---
title: Activities
url: https://platform.claude.com/docs/en/api/compliance/activities
---

# Activities

## Query compliance activities

**GET** `/v1/compliance/activities`

List compliance activities for the authenticated tenant.

The tenant is the caller's parent organization, or — for an organization
with no parent — the organization itself. Returns a paginated list of
compliance activities that can be filtered by various criteria.

Some sign-in, failed sign-in, and sign-out activities, and some changes to
the parent organization's security settings, apply to several
organizations. The feed records a copy of such an activity for each
organization it applies to. A key restricted to one organization returns
that organization's copies. A copy has its own `id`, and its
`organization_id` and `organization_uuid` identify the organization it was
copied to. A key for the parent organization never returns copies, even
when the request filters by `organization_ids[]`.

A page can hold fewer than `limit` activities while `has_more` is `true`,
so keep paging until `has_more` is `false`.

### Query parameters

- `"activity_types[]": optional array of "abuse_decision_received" or "account_deleted" or "account_migration_completed" or 711 more`

  Filter activities by type. See the response `data` schema for the additional fields each type returns. Cannot be combined with `exclude_activity_types[]`.

  - `"abuse_decision_received"`

    An external anti-abuse service reported a consequential decision about a sign-in or sign-up attempt.

  - `"account_deleted"`

    User-initiated self-service account deletion.

  - `"account_migration_completed"`

    A personal Claude account's migration into the organization finished: the migrated data is now part of the organization.

  - `"account_migration_failed"`

    A personal Claude account's migration into the organization did not complete.

  - `"account_migration_started"`

    A personal Claude account began migrating into the organization: its data, including conversations, projects and files, is being moved from the member's personal account into this organization.

  - `"admin_api_key_created"`

    An admin API key was created.

  - `"admin_api_key_deleted"`

    An admin API key was deleted.

  - `"admin_api_key_updated"`

    An admin API key was updated (renamed or activated/deactivated).

  - `"admin_connector_request_resolved"`

    Admin approved or dismissed pending member requests to enable an MCP connector.

  - `"admin_request_created"`

    Admin request created by an org member (seat upgrade, role upgrade, limit increase, join org, end-user invite).

  - `"admin_request_resolved"`

    A member's request for admin action, such as a request for the Developer role, was approved or dismissed. Recorded even when the decision changed nothing else about the member.

  - `"admin_setup_checklist_step_delegated"`

    A step of the Claude Enterprise admin setup checklist was delegated to a teammate — an organization member, or an email address that has not joined the organization yet — replacing any earlier delegation of that step.

  - `"admin_setup_checklist_step_delegation_cancelled"`

    The delegation of a Claude Enterprise admin setup checklist step was cancelled.

  - `"age_verified"`

    User age was verified.

    This activity type is retired: this feed no longer records age
    verifications. Activities of this type recorded earlier are still returned.

  - `"anonymous_mobile_login_attempted"`

    Anonymous mobile login was attempted.

  - `"anthropic_access"`

    An Anthropic employee accessed customer data under a permitted access reason.

  - `"api_key_created"`

    Activity logged when a new API key is created.

  - `"apple_watch_login_succeeded"`

    A user's Apple Watch was signed in to Claude through the Claude app on their iPhone.

  - `"audit_log_export_accessed"`

    Audit log export file was accessed/downloaded via signed URL.

  - `"audit_log_export_started"`

    Audit log export was initiated.

  - `"billing_detail_updated"`

    One of the organization's billing details was changed (a value was set or removed, or a change Anthropic proposed was accepted or declined); the value itself is not included.

  - `"billing_emails_updated"`

    The organization's billing email recipients were updated.

  - `"ccr_agent_created"`

    A Claude Code agent was created.

  - `"ccr_agent_deleted"`

    A Claude Code agent was deleted.

  - `"ccr_agent_proxy_anthropic_oidc_token_exchanged"`

    The Claude Code agent proxy exchanged a minted identity token for short-lived credentials in the organization's own cloud. Recorded for exchange targets only (such as "aws" and "gcp"; the "direct" target has no exchange step). One event is recorded per exchange call; a request served from the proxy's exchanged-credential cache does not exchange again and is not recorded here. Per-request detail for traffic the credentials were injected into is available in the agent proxy network events.

  - `"ccr_agent_proxy_anthropic_oidc_token_minted"`

    The Claude Code agent proxy minted a short-lived identity token for an anthropic_oidc credential. One event is recorded per fresh token issuance; a request served from the proxy's short-lived token cache does not mint a new token and is not recorded here. Per-request detail for traffic the credential was injected into is available in the agent proxy network events.

  - `"ccr_agent_proxy_credential_created"`

    A Claude Code agent proxy credential was created. Credentials hold the secrets the agent proxy injects into requests Claude Code sessions send to approved external services; each credential belongs to an agent proxy profile. Audit events carry only credential names and settings, never the secret material itself.

  - `"ccr_agent_proxy_credential_deleted"`

    A Claude Code agent proxy credential was deleted. Its secret material was removed and can no longer be sent to any host.

  - `"ccr_agent_proxy_credential_rotated"`

    A Claude Code agent proxy credential's secret material was replaced. The replacement keeps the same name, profile, and allowed hosts under a new credential identifier, and everything that referenced the old credential now uses the replacement.

  - `"ccr_agent_proxy_credential_updated"`

    A Claude Code agent proxy credential's settings were updated. Only the display name and the allowed host patterns can be updated; the secret material can only be replaced through a rotation.

  - `"ccr_agent_proxy_destination_created"`

    An agent proxy destination was created: a server to which a rule can send a session's allowed outbound requests in place of the host each request names.

  - `"ccr_agent_proxy_destination_deleted"`

    An agent proxy destination was deleted.

  - `"ccr_agent_proxy_network_events_listed"`

    A Claude Code network activity export was accessed for the given hour.

  - `"ccr_agent_proxy_profile_bound"`

    A Claude Code agent proxy profile was bound to a scope, applying its policy to Claude Code sessions in that scope.

  - `"ccr_agent_proxy_profile_created"`

    A Claude Code agent proxy profile was created. Agent proxy profiles are named, reusable bundles of access policy that administrators bind to parts of the organization.

  - `"ccr_agent_proxy_profile_deleted"`

    A Claude Code agent proxy profile was deleted, removing its policy from everything it was bound to.

  - `"ccr_agent_proxy_profile_unbound"`

    A Claude Code agent proxy profile was unbound from a scope, removing its policy from Claude Code sessions in that scope.

  - `"ccr_agent_proxy_profile_updated"`

    A Claude Code agent proxy profile's configuration was updated.

  - `"ccr_agent_proxy_provisioning_credential_rejected"`

    An organization owner rejected a credential that a teammate submitted via an agent proxy provisioning link: the credential and its disabled rule were deleted and the link was revoked. The actor is the owner; the submitter is recorded for attribution.

  - `"ccr_agent_proxy_provisioning_link_enabled"`

    An organization owner enabled a credential that a teammate submitted via an agent proxy provisioning link: the disabled rule created at submission was switched to enforce, so the credential now takes traffic. The actor is the owner; the submitter is the actor on the prior ccr_agent_proxy_provisioning_link_submitted event.

  - `"ccr_agent_proxy_provisioning_link_generated"`

    An organization owner generated a one-time agent proxy credential provisioning link so a teammate can submit a credential into the target agent proxy profile without holding the owner role.

  - `"ccr_agent_proxy_provisioning_link_revoked"`

    An organization owner revoked an unfilled agent proxy provisioning link.

  - `"ccr_agent_proxy_provisioning_link_submitted"`

    A teammate submitted a credential via an agent proxy provisioning link. The credential and a disabled rule are created; the credential takes traffic only after an organization owner enables the submitted credential. This event records the link-mediated lifecycle; the credential itself additionally emits ccr_agent_proxy_credential_created.

  - `"ccr_agent_proxy_rule_created"`

    An agent proxy rule was created. A rule decides what happens to a session's outbound requests that match it.

  - `"ccr_agent_proxy_rule_deleted"`

    An agent proxy rule was deleted.

  - `"ccr_agent_proxy_rule_updated"`

    An agent proxy rule was updated. An update replaces everything the rule matches and does, so the host name patterns here are the rule's complete set after the update.

  - `"ccr_agent_slack_access_scope_created"`

    A Claude Code agent was granted access to read or write in an additional Slack channel beyond the one it is assigned to.

  - `"ccr_agent_slack_access_scope_deleted"`

    A Claude Code agent's access to an additional Slack channel was revoked.

  - `"ccr_agent_slack_binding_created"`

    A Claude Code agent was assigned to a Slack channel or workspace as its dedicated agent.

  - `"ccr_agent_slack_binding_deleted"`

    A Claude Code agent's assignment to a Slack channel or workspace was removed.

  - `"ccr_agent_updated"`

    A Claude Code agent's configuration was updated. Also emitted with updated_fields ["is_virtual"] alone when an auto-provisioned agent is promoted to a configured one, whether by an update request targeting it or by binding an agent proxy profile to it.

  - `"ccr_channel_manager_added"`

    An org owner/admin assigned an organization member to manage the Claude-in-Slack configuration of one Slack channel.

  - `"ccr_channel_manager_removed"`

    An org owner/admin removed an organization member's assignment to manage the Claude-in-Slack configuration of one Slack channel.

  - `"ccr_cross_session_message_accepted"`

    A message from one of a user's Claude Code cloud sessions was accepted into another of the same user's sessions that requires a trusted device. A cloud session has no device, so the server checked that the sending session requires a trusted device too. The message text is not recorded.

  - `"ccr_role_channel_assignment_deleted"`

    CcrRoleChannelAssignmentDeleted is emitted when an org owner/admin removes an RBAC role's channel assignment row (the role reverts to granting zero channels).

  - `"ccr_role_channel_assignment_updated"`

    CcrRoleChannelAssignmentUpdated is emitted when an org owner/admin sets or replaces the list of Slack channels an RBAC role's holders may configure via the delegated Claude-in-Slack channel-manage surface.

  - `"ccr_routine_tags_updated"`

    The tags on a Claude Code routine (also called a scheduled task in the apps) were changed: a value was set or changed for some tag keys, or removed for others.

  - `"ccr_session_created"`

    A Claude Code session was created. A session is one coding interaction with Claude.

  - `"ccr_session_deleted"`

    A Claude Code session was deleted.

  - `"ccr_session_feedback_submitted"`

    A user sent feedback on a Claude Code session to Anthropic with part of the session's transcript, or with the ID of a model response in it; not every such report produces this activity.

  - `"ccr_session_file_added"`

    A user added a file to a Claude Code session; not every file added to a session produces this activity.

  - `"ccr_session_tags_updated"`

    The tags on a Claude Code session were changed: a value was set or changed for some tag keys, or removed for others.

  - `"ccr_session_updated"`

    A Claude Code session's settings were updated.

  - `"ccr_slack_channel_joined"`

    Claude's Slack app joined a public Slack channel at an organization administrator's request.

  - `"claude_artifact_access_failed"`

    An attempt to access an artifact failed.

  - `"claude_artifact_commented"`

    Comment activity on a published artifact: a comment was added, a thread's resolved state was changed, or a thread was deleted. The actor is the user who performed the action; the comment text itself is stored with the artifact and is not part of this record.

  - `"claude_artifact_comments_viewed"`

    An artifact's comments were viewed.

  - `"claude_artifact_connector_share_created"`

    A member turned on Live sharing for one of their connectors on an artifact. The calls they approved run with their access when other people view the artifact, as the organization's sharing settings allow. Results can be saved in the artifact.

  - `"claude_artifact_connector_share_revoked"`

    A member's share of a connector (MCP server) on an artifact was revoked, so the artifact no longer runs that connector's calls with the member's access; the actor is whoever revoked it, or the system when the sharing member was found to have view access only. A share can also stop working, for a time or for good, with no such record: for example when the artifact is deleted (see claude_published_artifact_deleted), when the member removes the connector or their account is removed, when the sharing member has not opened the artifact for a long time, when the sharing member no longer has direct access to the artifact, or when an administrator turns Live sharing off.

  - `"claude_artifact_created"`

    An artifact was created.

  - `"claude_artifact_duplicated"`

    A user duplicated an artifact they could view into a new artifact that they own. The actor is the user who created the copy; the source artifact is not modified.

  - `"claude_artifact_exported"`

    A person exported a Claude Docs document from its page on claude.ai, saved a file from an artifact's page, or sent a Claude Docs, Sheets or Slides file to Google Drive, or Claude or an artifact's code exported a document through the Claude Docs connector; one export can record more than one activity, and some exports by an artifact's code are not recorded.

  - `"claude_artifact_external_sharing_permission_updated"`

    An organization admin allowed one artifact to be shared outside the organization by link while the organization-wide external sharing setting was off, or revoked that permission.

  - `"claude_artifact_folder_created"`

    A folder for artifacts was created, inside another folder or in none.

  - `"claude_artifact_folder_moved"`

    A folder for artifacts was moved into, out of or between other folders, by its owner or by someone else, whether or not a folder is shared; the artifacts and folders inside it moved with it and were not recorded as moves of their own.

  - `"claude_artifact_invite_accepted"`

    Someone outside the organization signed in with a verified account and accepted an invitation to an artifact, and can now open it; recorded in the artifact owner's organization. The person who accepted is identified by `invitee_user_id`.

  - `"claude_artifact_invite_created"`

    A member invited (or re-invited) an email address outside the organization to an artifact; recorded in the artifact owner's organization with the inviting member as the actor.

  - `"claude_artifact_invite_revoked"`

    A member withdrew an invitation to an artifact for someone outside the organization, removing any access that invitation had granted; recorded in the artifact owner's organization with that member as the actor.

  - `"claude_artifact_invite_role_updated"`

    A member changed the access level of an email invitation to an artifact for someone outside the organization, whether the invitation was still pending or had been accepted; recorded in the artifact owner's organization with that member as the actor.

  - `"claude_artifact_listing_lock_updated"`

    An organization admin locked an artifact as unlisted, so that its owner cannot list it again, or removed the lock. A lock does not change who can open the artifact.

  - `"claude_artifact_moved"`

    An artifact was moved into, out of or between folders, by its owner or by someone else, whether or not a folder is shared; an artifact that leaves its folder as part of another event, such as its own deletion or the erasure of an account, might not be recorded as a move.

  - `"claude_artifact_organization_pin_updated"`

    An artifact was pinned so that members see it first among the organization's shared artifacts, or the pin was removed. Pinning does not change who can open the artifact.

  - `"claude_artifact_partner_send_requested"`

    A member used "Send to" on an artifact to ask Claude to make a copy in a partner application, whether or not Claude made it; the member's Claude app reports these requests, and some may not be recorded.

  - `"claude_artifact_published"`

    A new version of an artifact was published — for an artifact created in a chat this is the action that made it publicly viewable; for an artifact created outside a chat it is recorded when the artifact is saved, including saves of private artifacts and, for some artifacts, edits to stored content that make no new version, except that such edits, and automatic saves made while a person keeps editing, may be recorded periodically for that person rather than once per save; changes to who can access the artifact are recorded separately as claude_artifact_sharing_updated.

  - `"claude_artifact_sent_to_partner"`

    A member sent an export of an artifact to a partner application ("Send to …" on the artifact; a partner is a third-party application listed in Claude's connector directory): a file exported from the artifact was made available over a temporary link for the chosen partner to fetch. One activity is recorded per send, in the artifact owner's organization with the sending member as actor, whether or not the partner then retrieved the file; the partner's own import of the file is not part of this record. The file's name and contents are not recorded.

  - `"claude_artifact_sharing_updated"`

    An artifact's sharing settings were updated.

  - `"claude_artifact_type_default_updated"`

    An organization's default artifact for an artifact type (for example, its default design system) was set or cleared. Neither artifact named is itself modified.

  - `"claude_artifact_type_pin_updated"`

    An artifact was pinned or unpinned for an artifact type (for example, a design system was pinned so every member sees it in their picker). Neither artifact named is itself modified, and pinning does not change who can open it.

  - `"claude_artifact_viewed"`

    An artifact was viewed.

  - `"claude_chat_access_failed"`

    A user was denied access to a Claude.ai chat conversation.

  - `"claude_chat_created"`

    User created a chat.

  - `"claude_chat_deleted"`

    A Claude.ai chat conversation was deleted.

  - `"claude_chat_deletion_failed"`

    A request to delete a Claude.ai chat conversation failed.

  - `"claude_chat_settings_updated"`

    User updated the settings for a conversation.

  - `"claude_chat_snapshot_created"`

    User created/shared a chat snapshot.

  - `"claude_chat_snapshot_deleted"`

    User deleted/unshared a chat snapshot.

  - `"claude_chat_snapshot_viewed"`

    User viewed a chat snapshot (authenticated or public/unauthenticated).

  - `"claude_chat_sync_source_created"`

    A sync source was connected for syncing external content into Claude chats.

  - `"claude_chat_sync_source_deleted"`

    A sync source was disconnected from Claude chats.

  - `"claude_chat_sync_source_updated"`

    A Claude chat sync source's configuration was updated.

  - `"claude_chat_tags_updated"`

    The tags on a chat were changed: a value was set or changed for some tag keys, or removed for others.

  - `"claude_chat_updated"`

    A chat's metadata, such as its name or model, was updated.

  - `"claude_chat_viewed"`

    A user viewed a Claude.ai chat conversation.

  - `"claude_code_approvals_org_policy_updated"`

    An admin changed the organization policy setting of Claude Approvals for one GitHub organization: whether its policy applies, or which repository holds it.

  - `"claude_code_approvals_org_settings_updated"`

    Claude Approvals was set to on or off for the whole Claude organization. When the actor is a person, that person set it in the organization's settings. With a `system_actor`, a policy file in one of the organization's repositories turned it on. With an `anthropic_actor`, Anthropic staff turned it off. These last two happen only where the organization had no saved value.

  - `"claude_code_credential_revoked"`

    A Claude Code credential (runner pool key, agent proxy key, runner token, or session token) was revoked. The credential itself is never recorded.

  - `"claude_code_review_config_updated"`

    Claude Code Review configuration was enabled/disabled for an org.

  - `"claude_code_review_promo_enrolled"`

    An organization admin enrolled the organization in a Claude Code Review promotion, for example by claiming promotional credits.

  - `"claude_code_review_repository_added"`

    A repository was added to org-level Claude Code Review configuration.

  - `"claude_code_review_repository_removed"`

    A repository was removed from org-level Claude Code Review configuration.

  - `"claude_code_review_repository_updated"`

    A Claude Code Review repository configuration was updated.

  - `"claude_code_runner_deleted"`

    A self-hosted runner was forcibly removed from its pool. Sessions assigned to the runner were returned to the pool queue, unless a session had already been requeued repeatedly, in which case it was marked stuck instead of being requeued again.

  - `"claude_code_runner_pool_created"`

    A self-hosted runner pool for Claude Code was created.

  - `"claude_code_runner_pool_deleted"`

    A self-hosted runner pool was deleted.

  - `"claude_code_runner_pool_proxy_key_minted"`

    An administrator minted an agent proxy key for a self-hosted runner pool: a key a customer-run agent proxy trades for short-lived proxy tokens. It cannot register runners. The key itself is never recorded.

  - `"claude_code_runner_pool_secret_minted"`

    A registration key for a self-hosted runner pool was minted. Runners present this key to join the pool. The key itself is never recorded.

  - `"claude_code_runner_pool_session_queue_updated"`

    An admin changed a session's position in its self-hosted runner pool's queue: requeued it onto a different runner, dismissed it from the queue, or re-admitted it for another runner provisioning attempt.

  - `"claude_code_runner_pool_updated"`

    A self-hosted runner pool's settings were updated.

  - `"claude_code_security_center_config_updated"`

    Claude Code Security Center scanning was enabled/disabled for an org.

  - `"claude_code_security_scan_cancelled"`

    In-flight Claude Code Security scans were cancelled for a project.

  - `"claude_code_security_scan_created"`

    A Claude Code Security scan was started.

  - `"claude_code_security_scan_project_member_updated"`

    A person's access to a Claude Code Security scan project was granted, changed, or revoked.

  - `"claude_code_security_scan_project_updated"`

    A Claude Code Security scan project was archived, unarchived, created, or migrated to a new product experience, or a user paused the project's scheduled scanning, unpaused it, lifted a billing pause on it, or changed the project's settings.

  - `"claude_code_security_scan_project_visibility_updated"`

    A Claude Code Security scan project was shared with the organization or made private.

  - `"claude_code_security_scan_run_updated"`

    A single Claude Code Security scan run was archived, unarchived, or resumed after a billing pause.

  - `"claude_code_security_scan_schedule_deleted"`

    A recurring scan schedule was deleted for a Claude Code Security project.

  - `"claude_code_security_scan_schedule_updated"`

    A recurring scan schedule was set or replaced for a Claude Code Security project.

  - `"claude_code_security_vulnerability_deleted"`

    A Claude Code Security vulnerability finding was permanently deleted.

  - `"claude_code_security_vulnerability_fix_session_created"`

    A Claude Code remediation session was created for a Claude Code Security vulnerability finding.

  - `"claude_code_security_vulnerability_updated"`

    A Claude Code Security vulnerability finding was dismissed, restored, marked fixed, or reopened.

  - `"claude_code_security_webhook_created"`

    A Claude Code Security outbound webhook was created.

  - `"claude_code_security_webhook_deleted"`

    A Claude Code Security outbound webhook was deleted.

  - `"claude_code_security_webhook_secret_updated"`

    The HMAC signing secret for a Claude Code Security webhook was rotated.

  - `"claude_code_security_webhook_updated"`

    A Claude Code Security outbound webhook was updated.

  - `"claude_code_team_memory_acl_updated"`

    An RBAC group was added to or removed from the Claude Code team-memory ACL.

  - `"claude_code_team_memory_updated"`

    Claude Code team memory shared with the organization was updated.

  - `"claude_code_team_onboarding_guide_updated"`

    A Claude Code team onboarding guide was created, updated, or deleted.

  - `"claude_code_usage_data_deleted"`

    All of the organization's Claude Code usage data was deleted from its usage analytics.

  - `"claude_code_user_marketplaces_updated"`

    A user's Claude Code plugin marketplace selections were updated on Anthropic servers.

  - `"claude_code_user_memory_updated"`

    A user's synced private Claude Code memory was updated or deleted on Anthropic servers.

  - `"claude_code_user_plugins_updated"`

    A user's Claude Code plugin selections — which plugins are installed and enabled — were updated on Anthropic servers.

  - `"claude_code_user_settings_updated"`

    A user's synced Claude Code settings were updated or deleted on Anthropic servers.

  - `"claude_command_created"`

    Command was created.

  - `"claude_command_deleted"`

    Command was deleted.

  - `"claude_command_replaced"`

    Command was replaced.

  - `"claude_desktop_deployment_configuration_updated"`

    An administrator created or replaced the organization's Claude Desktop deployment configuration, which tells members' desktop apps which inference provider to use and which desktop policies apply; the event records the resulting provider, status and version, which endpoint settings changed and the host names they pointed at before and after, which settings that run or read something on members' machines changed, and which non-URL provider / project / account / client settings changed -- not the configuration content.

  - `"claude_directory_case_created"`

    A member of the organization opened a case in the Claude directory, such as a request for Verified status or an appeal of a directory decision.

  - `"claude_directory_case_replied"`

    A member of the organization replied to one of the organization's open cases in the Claude directory.

  - `"claude_directory_domain_added"`

    An organization added a domain name it intends to prove it controls; this is separate from the organization's email domains.

  - `"claude_directory_domain_checked"`

    A check was made of whether an organization controls a domain name it added; this is separate from the organization's email domains.

  - `"claude_directory_domain_removed"`

    An organization removed a domain name it had added; this is separate from the organization's email domains. Also recorded when an organization adds again a domain name that it did not prove in the time allowed: the name is removed and added anew, so a `claude_directory_domain_added` record for the same name is created just after this one.

  - `"claude_enterprise_upgrade_credit_updated"`

    An organization admin cancelled, or turned back on, the monthly usage credit the organization receives for upgrading from the Team plan to the Enterprise plan, together with the recurring monthly charge that accompanies it.

  - `"claude_file_access_failed"`

    A user was denied access to a file in Claude.ai.

  - `"claude_file_deleted"`

    A file was deleted.

  - `"claude_file_exported"`

    A file was exported from Claude to an external storage destination, or a person used a Claude app to download a file from the sandbox of a chat, their own or one shared with them. Downloading several files at once is one activity. A file downloaded by its file ID is recorded as `claude_file_viewed` instead.

  - `"claude_file_imported"`

    Claude downloaded a file, or part of one, from a connector.

  - `"claude_file_text_extracted"`

    Text was extracted from a file that a user added, and the file had a Microsoft Purview sensitivity label.

  - `"claude_file_uploaded"`

    A file was uploaded.

  - `"claude_file_viewed"`

    A user viewed a file in Claude.ai.

  - `"claude_gdrive_integration_created"`

    A Google Drive integration was enabled for the organization.

  - `"claude_gdrive_integration_deleted"`

    A Google Drive integration was disabled for the organization.

  - `"claude_gdrive_integration_updated"`

    A Google Drive integration's configuration was updated.

  - `"claude_github_integration_created"`

    A GitHub integration was enabled for the organization.

  - `"claude_github_integration_deleted"`

    A GitHub integration was disabled for the organization.

  - `"claude_github_integration_updated"`

    A GitHub integration's configuration was updated.

  - `"claude_insights_attribution_setting_updated"`

    An organization admin set the organization's setting that allows Smart Reports to be opened in the rendering that attributes findings to individual, identified members (off: no member can open that rendering). Every write is recorded, so the two values are equal when the setting was written with the value it already had.

  - `"claude_insights_report_archived"`

    A Smart Report was archived, hiding it from the organization's default report list, by an organization admin or by the delegate who ran it (a member the organization allowed to run reports on a limited scope).

  - `"claude_insights_report_attribution_viewed"`

    A Smart Report was viewed or downloaded with its usage findings attributed to individual, identified members of the organization (rather than in the default rendering, which identifies no member), one session it lists was inspected from that attributed rendering, or an organization admin was shown which members one of its recommendations suggests.

  - `"claude_insights_report_deleted"`

    An archived Smart Report was permanently deleted, by an organization admin or by the delegate who ran it (a member the organization allowed to run reports on a limited scope): its document was removed; purge_confirmed says whether it was also removed from the organization's report list.

  - `"claude_insights_report_feedback_submitted"`

    Feedback was submitted on a Smart Report by an organization admin, by the delegate who ran it (a member the organization allowed to run reports on a limited scope), or by a member it was shared with. The event records which report was rated, not the ratings themselves or the member's written comment.

  - `"claude_insights_report_renamed"`

    A Smart Report was renamed, by an organization admin or by the delegate who ran it (a member the organization allowed to run reports on a limited scope).

  - `"claude_insights_report_sharing_updated"`

    An organization admin, or the delegate who ran the report (a member the organization allowed to run reports on a limited scope), changed who a Smart Report is shared with: the organization members who may open the report by link, and whether they may open the rendering that attributes findings to individual members.

  - `"claude_insights_report_template_created"`

    An organization admin saved a new Smart Reports template that reports can be started from.

  - `"claude_insights_report_template_deleted"`

    An organization admin permanently deleted one of the organization's Smart Reports templates; reports already started from it are kept.

  - `"claude_insights_report_template_updated"`

    An organization admin saved changes to one of the organization's Smart Reports templates.

  - `"claude_insights_report_triggered"`

    A Smart Report was triggered by an organization admin, or by a delegate: a member the organization allowed to run reports on a limited scope. A Smart Report is an aggregate analysis of the organization's usage over a date range, optionally scoped to one or more directory groups, to a directory attribute's values, or to product surfaces.

  - `"claude_insights_report_unarchived"`

    An archived Smart Report was restored to the organization's default report list, by an organization admin or by the delegate who ran it (a member the organization allowed to run reports on a limited scope).

  - `"claude_insights_report_viewed"`

    A Smart Report was viewed or downloaded in its default rendering, which identifies no member of the organization (viewing or downloading the rendering that attributes findings to individual members is recorded as a separate activity).

  - `"claude_insights_resource_access_updated"`

    Which directory groups, or which values of one directory attribute, a member may run Smart Reports on (the member's delegated scope) changed: an organization admin set or revoked it, or Smart Reports itself (a system actor) revoked it when the member left the organization.

  - `"claude_organization_settings_updated"`

    Organization settings were updated.

  - `"claude_plugin_archive_accessed"`

    A version archive of a member-owned plugin, containing that member's own files, was downloaded.

  - `"claude_plugin_created"`

    Plugin was created.

  - `"claude_plugin_deleted"`

    Plugin was deleted.

  - `"claude_plugin_disabled"`

    User disabled a plugin for their account.

  - `"claude_plugin_downloaded"`

    The archive of the plugin version a member was served was downloaded to install or update the plugin in one of the member's Claude apps (Claude in the browser, the Claude desktop app, Claude Code, or a cloud session). Recorded when the member explicitly installs, updates or downloads the plugin (user_action), and when a fetch creates the member's install record for the plugin — its first delivery to them, whether a background sync of a plugin distributed to them or their own first install, which then carries both records (first_delivery). A plugin the member enabled in Claude is on the feed as claude_plugin_enabled and its later delivery by a client's background sync is not recorded again; nor are re-syncs, or fetches that only display the plugin's files in the browser.

  - `"claude_plugin_enabled"`

    User enabled a plugin for their account.

  - `"claude_plugin_listed_web_request_sites_accepted"`

    The new sites in a plugin version were accepted for the organization by an admin, so Claude can reach them.

  - `"claude_plugin_replaced"`

    Plugin was replaced.

  - `"claude_plugin_security_scan_completed"`

    A security scan of a plugin completed and produced a verdict.

  - `"claude_plugin_security_scan_override_updated"`

    An administrator allowed a plugin version despite its security scan's verdict, or that allowance was revoked.

  - `"claude_plugin_served_version_updated"`

    A plugin's served version was updated: an administrator or the owner chose a version, a saved or synchronized version became the served version, or an accepted library submission was published into the plugin.

  - `"claude_plugin_updated"`

    Plugin was updated.

  - `"claude_plugin_version_created"`

    A new version of a plugin was created.

  - `"claude_project_archived"`

    A Claude project was archived.

  - `"claude_project_created"`

    A Claude project was created.

  - `"claude_project_deleted"`

    A Claude project was deleted.

  - `"claude_project_document_access_failed"`

    An attempt to access a document in a Claude project failed.

  - `"claude_project_document_bulk_deletion_audit_truncated"`

    A bulk request to delete documents from a Claude project failed with more documents requested than were individually recorded in the audit log.

  - `"claude_project_document_deleted"`

    A document was deleted from a Claude project.

  - `"claude_project_document_deletion_failed"`

    A request to delete a document from a Claude project failed.

  - `"claude_project_document_updated"`

    The content of a document in a Claude project was replaced in place.

  - `"claude_project_document_uploaded"`

    A document was uploaded to a Claude project.

  - `"claude_project_document_viewed"`

    A document in a Claude project was viewed.

  - `"claude_project_file_access_failed"`

    An attempt to access a file in a Claude project failed.

  - `"claude_project_file_bulk_deletion_audit_truncated"`

    A bulk request to delete files from a Claude project failed with more files requested than were individually recorded in the audit log.

  - `"claude_project_file_deleted"`

    A file was deleted from a Claude project.

  - `"claude_project_file_deletion_failed"`

    A request to delete a file from a Claude project failed.

  - `"claude_project_file_uploaded"`

    A file was uploaded to a Claude project.

  - `"claude_project_reported"`

    A Claude project was reported.

  - `"claude_project_sharing_updated"`

    A Claude project's sharing settings were updated.

  - `"claude_project_sync_source_created"`

    A sync source was connected to a Claude project's knowledge base.

  - `"claude_project_sync_source_deleted"`

    A sync source was disconnected from a Claude project's knowledge base.

  - `"claude_project_sync_source_updated"`

    A Claude project sync source's configuration was updated.

  - `"claude_project_tag_key_created"`

    A tag key for Claude projects, such as a cost code, was created.

  - `"claude_project_tag_key_updated"`

    A tag key for Claude projects was archived or made active again, its setting for asking for a value on new projects or for allowing or requiring the key on chats and sessions was changed, or it was switched between accepting any value and accepting only values from its list.

  - `"claude_project_tag_key_values_updated"`

    Values were added to, put back on or archived from the list of values a tag key for Claude projects accepts.

  - `"claude_project_tags_updated"`

    The tags on a Claude project were changed: a value was set or changed for some tag keys, or removed for others.

  - `"claude_project_viewed"`

    A Claude project was viewed.

  - `"claude_published_artifact_deleted"`

    A published artifact was deleted or unpublished — by its creator, by an organization admin, through the Compliance API, or by Anthropic (for example, when it was removed for a policy violation); one artifact can have more than one of these activities, such as when its deletion is retried.

  - `"claude_published_artifact_restored"`

    A published artifact that Anthropic had unpublished was made available again by Anthropic, reversing any `claude_published_artifact_deleted` activity recorded for it.

  - `"claude_pubsec_identity_configured"`

    SAML IdP configuration updated for a public sector organization.

  - `"claude_security_access_token_created"`

    A user created a personal access token for the Claude Security API.

  - `"claude_security_access_token_revoked"`

    A user revoked one of their personal access tokens for the Claude Security API. Some revocations are not recorded, such as those made outside Claude Security.

  - `"claude_security_finding_deleted"`

    A Claude Security finding was permanently deleted by a user.

  - `"claude_security_finding_updated"`

    A Claude Security finding was resolved or reopened by a user, or by an automated Claude Security process (a system actor whose service field names the process).

  - `"claude_security_knowledge_document_created"`

    A knowledge document was created in a Claude Security scan project.

  - `"claude_security_knowledge_document_deleted"`

    A knowledge document was deleted from a Claude Security scan project.

  - `"claude_security_knowledge_document_updated"`

    A Claude Security scan project's knowledge document, such as its threat model, was changed.

  - `"claude_security_knowledge_document_version_restored"`

    An earlier version of a Claude Security scan project's knowledge document, such as its threat model, was written back as the document's newest version.

  - `"claude_security_scan_project_asset_added"`

    A repository was added to a Claude Security scan project.

  - `"claude_security_scan_project_asset_removed"`

    A repository was removed from a Claude Security scan project.

  - `"claude_security_scan_project_asset_updated"`

    A repository's scan settings, such as its branch or directories, were changed in a Claude Security scan project.

  - `"claude_security_scan_project_ownership_transferred"`

    Ownership of a Claude Security scan project was transferred to a member of the organization.

  - `"claude_skill_auto_disabled"`

    A skill that had been turned on for a member automatically was turned off for them automatically, not by the member; reason says why.

  - `"claude_skill_auto_enabled"`

    A skill was turned on for a member automatically, not by the member; trigger gives the cause, such as another member sharing an eligible skill with them.

  - `"claude_skill_created"`

    Skill was created.

    For a skill that works as a plugin, claude_plugin_created is recorded
    instead.

  - `"claude_skill_deleted"`

    Skill was deleted.

    For a skill that works as a plugin, claude_plugin_deleted is recorded
    instead.

  - `"claude_skill_disabled"`

    User disabled a skill for their account.

    For a skill that works as a plugin, claude_plugin_disabled is recorded
    instead.

  - `"claude_skill_downloaded"`

    A member explicitly downloaded a skill's files to their device: the Download action in Claude, a single file saved from the skill viewer, or an install they asked one of their Claude apps for. Background syncs to the Claude apps, viewing a skill in the app and services reading a skill on the member's behalf are not recorded.

  - `"claude_skill_enabled"`

    User enabled a skill for their account.

    For a skill that works as a plugin, claude_plugin_enabled is recorded
    instead.

  - `"claude_skill_replaced"`

    Skill was replaced.

    For a skill that works as a plugin, claude_plugin_version_created is
    recorded instead.

  - `"claude_skill_security_scan_completed"`

    A security scan of a skill completed and produced a verdict.

    For a skill that works as a plugin, claude_plugin_security_scan_completed
    is recorded instead.

  - `"claude_skill_security_scan_override_updated"`

    An administrator allowed a skill version despite its security scan's verdict, or that allowance was revoked.

    For a skill that works as a plugin,
    claude_plugin_security_scan_override_updated is recorded instead.

  - `"claude_skill_served_version_updated"`

    A skill's served version, the version that members get, was updated: an administrator or the owner chose a version, a saved version became the served version, or an accepted library submission was published into the skill. A new version that is served as soon as it is saved may appear only as claude_skill_version_created.

    For a skill that works as a plugin, claude_plugin_served_version_updated is
    recorded instead.

  - `"claude_skill_version_created"`

    A new version of a skill was created.

    For a skill that works as a plugin, claude_plugin_version_created is
    recorded instead.

  - `"claude_survey_closed"`

    An organization admin closed an in-app survey before its end date, ending the collection of responses; a survey that reaches its end date records no event.

  - `"claude_survey_created"`

    An organization admin launched an in-app survey to its chosen audience, opening it immediately or at a scheduled start time.

  - `"claude_survey_deleted"`

    An organization admin permanently deleted a closed in-app survey together with every response collected for it.

  - `"claude_survey_response_submitted"`

    A member submitted their response to an in-app survey run by their organization; the record omits the response content, and a retried submission can produce more than one record for the same response.

  - `"claude_survey_responses_exported"`

    An organization admin downloaded a survey's responses as a CSV file, one row per response with the member's email address (blank if it is no longer available, for example because they left the organization), the groups, department and cost center they were invited through, the product they answered in, the submission time, and their answers.

  - `"claude_user_role_updated"`

    A user's role within the organization was changed, or the user was added to or removed from the organization.

  - `"claude_user_seat_tier_updated"`

    An organization member's seat tier was changed. A null `previous_seat_tier` means the member previously had no seat assigned; a null `current_seat_tier` means the seat was removed.

  - `"claude_user_settings_updated"`

    User updated their personal settings. Only changes to `account_advisor_memory_enabled`, `analysis_tool_enabled`, `artifacts_enabled`, `claude_code_pr_steward_enabled`, `claude_code_pr_steward_instructions`, `claude_code_workflows_enabled`, `cli_op_permissions_enabled`, `conversation_preferences`, `cowork_global_instructions`, `enabled_saffron` (memory, when saved for one organization), `google_calendar_integration_enabled`, `mcp_tools_enabled`, `past_chat_search_enabled` (when saved for one organization) and `web_search_enabled` are recorded; older events may also list other settings. The `previous_value` and `current_value` of `mcp_tools_enabled` can be null or absent, and are always null when `organization_id` is null.

  - `"cli_plugin_exec_policy_updated"`

    Admin set or cleared the per-op permission ceiling for a plugin CLI.

  - `"compliance_api_accessed"`

    Logging event auto-generated for each compliance API request.

  - `"compliance_review_case_responded"`

    A customer's response closed a review case through the Compliance API.

  - `"cowork_session_updated"`

    A Cowork session was updated.

  - `"design_project_artifact_published"`

    A Claude Design project's content was published as a claude.ai artifact, making a snapshot of one of its files viewable outside the project's sharing settings.

  - `"design_project_created"`

    A Claude Design project was created.

  - `"design_project_deleted"`

    A Claude Design project was deleted.

  - `"design_project_member_added"`

    A member was granted access to a Claude Design project.

  - `"design_project_member_removed"`

    A member's access to a Claude Design project was revoked.

  - `"design_project_member_role_updated"`

    A Claude Design project member's role was changed.

  - `"design_project_published"`

    A Claude Design template or design system was published, making it discoverable by everyone in its organization.

  - `"design_project_sharing_updated"`

    A Claude Design project's link-sharing settings were changed — who the project's link works for, and what people opening it through the link may do. Access granted to individual members is reported separately (see design_project_member_added).

  - `"design_project_statement_accepted"`

    A member at a HIPAA organization chose to move Claude Design projects to claude.ai artifacts after being shown a statement about the move.

  - `"design_project_unpublished"`

    A Claude Design template or design system was unpublished, removing it from its organization's shared gallery.

  - `"design_project_updated"`

    A Claude Design project's metadata was updated.

  - `"design_project_version_restored"`

    A Claude Design project's working tree was rolled back to a previously saved version, replacing its current files with that version's files.

  - `"design_project_viewed"`

    A Claude Design project's content was read. The surface field records which kind of read — a project open, a full-content read, a single-file read, a saved-version read, or an export request. The actor is the reader.

    This activity type is retired: project content reads are no longer
    recorded. Events of this type may still appear in feeds for reads that
    occurred while it was active.

  - `"design_systems_migration_started"`

    A member started a migration run that publishes Claude Design projects, of the types listed in project_types, as claude.ai artifacts.

  - `"design_systems_migration_stop_requested"`

    A member asked to stop a migration of Claude Design projects to claude.ai artifacts before it ended: from then on the migration starts publishing no further projects and does not interrupt any it is already publishing. Only an accepted request is recorded, and at most one for each migration.

  - `"desktop_extension_allowlisted"`

    A desktop extension was added to an org's allowlist.

  - `"desktop_extension_blocklisted"`

    A desktop extension was added to the global blocklist.

  - `"desktop_extension_deleted"`

    A desktop extension was deleted, either globally by an admin or org-scoped by an org owner.

  - `"desktop_extension_removed_from_allowlist"`

    A desktop extension was removed from an org's allowlist.

  - `"desktop_extension_unblocked"`

    A desktop extension was removed from the global blocklist.

  - `"desktop_extension_uploaded"`

    A desktop extension was uploaded, either globally by an admin or org-scoped by an org owner.

  - `"desktop_extension_version_uploaded"`

    A new version of an existing org-owned desktop extension was uploaded.

  - `"domain_claim_cancelled"`

    A pending domain claim was cancelled before it took effect, so the personal accounts on the claimed domains will no longer be migrated or deactivated at its deadline.

  - `"domain_claim_deadline_updated"`

    The migration deadline of a pending domain claim was moved to a later or an earlier date by Anthropic staff or an automated process.

  - `"domain_claim_initiated"`

    Domain capture claim initiated over personal accounts on verified domains.

  - `"end_user_invite_requested"`

    Non-admin member submitted an invite request for a new org member.

  - `"environment_archived"`

    An environment was archived.

  - `"environment_created"`

    An environment was created.

  - `"environment_deleted"`

    An environment was deleted.

  - `"environment_token_minted"`

    An environment access token, which the Claude Console calls an environment key, was generated.

  - `"environment_token_revoked"`

    An environment access token, which the Claude Console calls an environment key, was revoked.

  - `"environment_updated"`

    An environment was updated.

  - `"extra_usage_billing_enabled"`

    Usage credit billing was enabled for an organization.

  - `"extra_usage_credit_granted"`

    A promotional usage credit grant was claimed.

  - `"extra_usage_spend_limit_created"`

    Usage credit spend limit was created.

  - `"extra_usage_spend_limit_deleted"`

    Usage credit spend limit was deleted.

  - `"extra_usage_spend_limit_increase_request_approved"`

    A usage credit spend limit increase request was approved.

  - `"extra_usage_spend_limit_increase_request_denied"`

    A usage credit spend limit increase request was denied.

  - `"extra_usage_spend_limit_updated"`

    Usage credit spend limit was updated.

  - `"ghe_configuration_created"`

    Admin created a GHE configuration.

  - `"ghe_configuration_deleted"`

    Admin deleted a GHE configuration.

  - `"ghe_configuration_updated"`

    Admin updated a GHE configuration. Previous/new field pairs are recorded only for settings that changed in the update; secret credentials are never recorded, only whether they were replaced.

  - `"ghe_user_connected"`

    User connected to a GHE instance.

  - `"ghe_user_disconnected"`

    User disconnected from a GHE instance.

  - `"ghe_webhook_signature_invalid"`

    Webhook signature validation failed.

  - `"github_app_installation_linked"`

    An installation of the Claude GitHub App or the Claude Approvals GitHub App (a GitHub organization or user account where the App is installed) was linked to the organization, letting the organization's Claude Code features act on that GitHub account's repositories through it.

  - `"github_app_installation_unlinked"`

    An installation of the Claude GitHub App or the Claude Approvals GitHub App was unlinked from the organization, so the organization's Claude Code features can no longer act on that GitHub account's repositories through it.

  - `"github_app_link_allowlist_updated"`

    The organization's allowlist of GitHub accounts for the Claude GitHub App was turned on or off, or the accounts on it were changed.

  - `"github_token_import"`

    A user attempted to import a personal GitHub access token for use with Claude Code. The `result` field indicates the outcome of the import (imported, rejected, or failed).

  - `"gitlab_configuration_created"`

    An organization admin created a self-managed GitLab configuration for syncing plugin marketplaces.

  - `"gitlab_configuration_deleted"`

    An organization admin deleted a self-managed GitLab configuration.

  - `"gitlab_configuration_updated"`

    An organization admin updated a self-managed GitLab configuration. Previous/new field pairs are recorded only for settings that changed in the update; secret credentials are never recorded, only whether they were replaced.

  - `"group_created"`

    A group was created (RBAC admin or SCIM provisioning).

  - `"group_deleted"`

    A group was deleted (RBAC admin or SCIM provisioning).

  - `"group_list_viewed"`

    Admin viewed the list of RBAC groups.

  - `"group_member_added"`

    One or more members were added to a group.

  - `"group_member_addition_failed"`

    A request to add members to a group failed. Some of the requested members may have been added before the failure.

  - `"group_member_list_viewed"`

    Admin viewed the members of an RBAC group.

  - `"group_member_removal_failed"`

    A request to remove members from a group failed. Some of the requested members may have been removed before the failure.

  - `"group_member_removed"`

    One or more members were removed from a group.

  - `"group_project_shares_revoked"`

    An RBAC group's project shares in one organization were revoked in bulk.

  - `"group_skill_shares_revoked"`

    An RBAC group's skill shares in one organization were revoked in bulk.

  - `"group_updated"`

    A group was updated (RBAC admin or SCIM provisioning).

  - `"group_viewed"`

    A group was viewed.

  - `"group_visibility_updated"`

    An RBAC group's visibility policy was updated.

  - `"inference_hooks_circuit_breaker_tripped"`

    The organization's Inference hooks circuit breaker tripped automatically: calls to the organization's Inference hooks endpoint crossed a failure threshold, and inspection was suspended to protect live traffic. While tripped, requests are handled according to the organization's failure handling setting — allowed through uninspected (fail open) or rejected (fail closed) — and no per-request Inference hooks activities are recorded. Inspection turns back on by itself once the organization's Inference hooks endpoint returns a valid allow or deny answer to Anthropic's test request again, at least 3 minutes after the trip. An administrator can also end the tripped state by re-enabling Inference hooks inspection. If an administrator saves the Inference hooks settings after the trip (even without changing anything) or generates a new signing secret, inspection no longer turns back on by itself and stays off until an administrator re-enables it.

  - `"inference_hooks_config_deleted"`

    Inference hooks configuration was removed for the organization.

  - `"inference_hooks_config_updated"`

    Inference hooks configuration was created or updated for the organization.

  - `"inference_hooks_request_denied"`

    Inference hooks inspection denied a request. The request was blocked.

  - `"inference_hooks_request_failed_open"`

    A request proceeded without Inference hooks inspection because a verdict could not be obtained and the organization's Inference hooks configuration is set to fail open.

  - `"inference_hooks_signing_secret_generated"`

    A request signing secret was generated for the organization's Inference hooks configuration.

  - `"integration_user_connected"`

    User connected to an integration.

  - `"integration_user_disconnected"`

    User disconnected from an integration.

  - `"invoice_collection_method_updated"`

    Invoice collection method was changed.

  - `"lti_launch_initiated"`

    LTI launch was initiated.

  - `"lti_launch_success"`

    LTI launch completed successfully.

  - `"lti_platform_created"`

    Anthropic staff created an LTI platform integration on behalf of an org.

  - `"lti_platform_updated"`

    Anthropic staff updated an LTI platform integration on behalf of an org.

  - `"magic_link_login_failed"`

    A magic link sign-in attempt failed.

  - `"magic_link_login_initiated"`

    A user requested a magic link sign-in email.

  - `"magic_link_login_succeeded"`

    A user successfully signed in with a magic link email.

  - `"managed_organization_setup_completed"`

    Managed (AWS Marketplace) organization setup was completed.

  - `"marketplace_created"`

    Admin created an organization marketplace.

  - `"marketplace_deleted"`

    Admin deleted an organization marketplace.

  - `"marketplace_manager_role_assigned"`

    Admin allowed an RBAC custom role to manage an organization plugin marketplace.

  - `"marketplace_manager_role_unassigned"`

    Admin stopped an RBAC custom role from managing an organization plugin marketplace.

  - `"marketplace_updated"`

    Admin updated an organization marketplace.

  - `"marketplace_webhook_deleted"`

    Admin removed the GitHub push webhook for a marketplace.

  - `"marketplace_webhook_provisioned"`

    Admin provisioned a GitHub push webhook for a marketplace.

  - `"mcp_directory_server_created"`

    The organization created a draft MCP directory listing.

  - `"mcp_directory_server_deleted"`

    The organization deleted its MCP directory listing.

  - `"mcp_directory_server_published"`

    The organization published its approved MCP directory listing.

  - `"mcp_directory_server_updated"`

    The organization changed its MCP directory listing.

  - `"mcp_server_created"`

    An MCP server was added to the organization.

  - `"mcp_server_deleted"`

    An MCP server was removed from the organization.

  - `"mcp_server_managed_auth_issuer_registered"`

    An administrator asked an MCP server's authorization server to trust an identity issuer for the organization's enterprise managed authorization (auto-connect); the event is recorded whether the server accepted the request, refused it or gave no clear answer. Most attempts that ended before Claude tried to send the request, for example because the administrator declined at the authorization server's sign-in page, are not recorded, and rarely an attempt that got further may also go unrecorded.

  - `"mcp_server_managed_auth_token_exchanged"`

    A user attempted to obtain an access token for an MCP server via enterprise managed authorization (auto-connect). This event reports the outcomes of attempted token exchanges. Repeated failures with the same cause may be reported once until the cause changes, and requests refused before a token exchange is attempted are not reported, except the "connector_scope_not_granted" and "identity_assertion_refused" failures described under error_type.

  - `"mcp_server_managed_auth_updated"`

    An MCP server's enterprise managed authorization (auto-connect) settings were set, changed, or cleared, including when they were supplied while the server was being added or edited. Fields without a "previous_" prefix describe the settings after the change and are null when the server has no managed authorization settings afterwards; "previous_" fields describe the settings before the change and are null when the server had none before (always the case for a newly added server).

  - `"mcp_server_updated"`

    An MCP server's configuration was updated.

  - `"mcp_tool_policy_updated"`

    The permission restriction for an MCP tool was set or cleared.

  - `"meeting_assistant_access_failed"`

    A request to start or stop the Claude Meetings assistant was refused.

  - `"meeting_assistant_started"`

    The Claude Meetings assistant was started for a meeting on a member's behalf, to join as a separate participant and write its notes to a Claude project.

  - `"meeting_assistant_stopped"`

    The Claude Meetings assistant was stopped by a member or by the service.

  - `"meeting_assistant_updated"`

    The Claude Meetings assistant joined a meeting, did not join it or left it, was asked to pause or resume, or was told whether to treat an external guest as a colleague in the meeting.

  - `"meeting_notes_distributed"`

    The Claude Meetings assistant's notes of a meeting were distributed after the meeting, or could not be.

  - `"meeting_trusted_guest_added"`

    A member added an external guest to their list of trusted guests for meetings.

  - `"meeting_trusted_guest_removed"`

    A member removed an external guest from their list of trusted guests for meetings.

  - `"org_analytics_api_capability_updated"`

    Organization analytics_api capability was enabled or disabled.

  - `"org_ban_appeal_submitted"`

    A member asked Anthropic to review a ban on the organization.

  - `"org_bulk_delete_initiated"`

    Organization bulk deletion was initiated.

  - `"org_capability_grant_added"`

    A capability grant was added to a workspace, a role, or a cloud account linked in the Verification Portal.

  - `"org_capability_grant_removed"`

    A capability grant was removed from a workspace, a role, or a cloud account linked in the Verification Portal.

  - `"org_chat_cowork_unified_disabled"`

    The organization's setting for the unified Chat and Cowork experience was turned off.

  - `"org_chat_cowork_unified_enabled"`

    The organization's setting for the unified Chat and Cowork experience was turned on.

  - `"org_claude_code_data_sharing_disabled"`

    Organization Claude Code data sharing was disabled.

  - `"org_claude_code_data_sharing_enabled"`

    Organization Claude Code data sharing was enabled.

  - `"org_claude_code_desktop_disabled"`

    Organization Claude Code Desktop was disabled.

  - `"org_claude_code_desktop_enabled"`

    Organization Claude Code Desktop was enabled.

  - `"org_claude_code_managed_settings_assignment_deactivated"`

    A group with an assigned Claude Code managed-settings profile was deleted, so the profile no longer applies through that group.

  - `"org_claude_code_managed_settings_assignments_updated"`

    The organization's Claude Code group-based managed-settings assignment list was replaced: the ranked mapping of user groups to settings profiles, and the optional catch-all profile for users in no listed group.

  - `"org_claude_code_managed_settings_mode_updated"`

    The organization's Claude Code managed-settings serving mode was switched between the single organization-wide settings document and group-based profiles.

  - `"org_claude_code_managed_settings_profile_created"`

    A Claude Code managed-settings profile was created for the organization. Profile contents are referenced by identifier and version; the settings document itself is not part of the activity record.

  - `"org_claude_code_managed_settings_profile_deleted"`

    A Claude Code managed-settings profile was deleted.

  - `"org_claude_code_managed_settings_profile_updated"`

    A Claude Code managed-settings profile was updated (renamed, or its settings document replaced). Profile contents are referenced by identifier and version; the settings document itself is not part of the activity record.

  - `"org_claude_code_zero_data_retention_disabled"`

    A primary owner disabled zero data retention for Claude Code, so Claude Code content is retained according to the organization's data retention settings.

  - `"org_compliance_api_settings_updated"`

    Organization compliance API settings were updated.

  - `"org_connector_domain_guard_updated"`

    Enterprise admin changed whether connectors are restricted to verified domains.

  - `"org_cowork_act_without_asking_mode_disabled"`

    The "Act without asking" mode in Cowork was disabled for the organization, so members can no longer let Claude act without asking for approval.

  - `"org_cowork_act_without_asking_mode_enabled"`

    The "Act without asking" mode in Cowork was enabled for the organization, allowing members to let Claude act without asking for approval.

  - `"org_cowork_agent_disabled"`

    Organization Cowork Agent was disabled.

  - `"org_cowork_agent_enabled"`

    Organization Cowork Agent was enabled.

  - `"org_cowork_auto_mode_disabled"`

    The "Auto" permission mode in Cowork was disabled for the organization, so members can no longer let Claude approve its own actions after a safety check.

  - `"org_cowork_auto_mode_enabled"`

    The "Auto" permission mode in Cowork was enabled for the organization, allowing members to let Claude approve its own actions after a safety check.

  - `"org_cowork_browser_pane_disabled"`

    The in-app browser in Cowork was disabled for the organization, so Claude can no longer open or use websites in a browser pane during members' Cowork sessions.

  - `"org_cowork_browser_pane_enabled"`

    The in-app browser in Cowork was enabled for the organization, letting Claude open and use websites in a browser pane during members' Cowork sessions.

  - `"org_cowork_disabled"`

    Organization cowork was disabled.

  - `"org_cowork_enabled"`

    Organization cowork was enabled.

  - `"org_cowork_mcp_always_allow_disabled"`

    The "Always allow" option for connector tools in Cowork was disabled for the organization, so each use of a connector tool that can make changes requires approval. Read-only connector tools are not affected by this setting.

  - `"org_cowork_mcp_always_allow_enabled"`

    The "Always allow" option for connector tools in Cowork was enabled for the organization, letting members approve a connector tool that can make changes once and allow its later uses automatically. Read-only connector tools are not affected by this setting.

  - `"org_cowork_otlp_settings_updated"`

    The organization's Cowork OpenTelemetry monitoring export settings were updated.

  - `"org_cowork_remote_disabled"`

    Running Cowork in the cloud was disabled for the organization, so members can no longer run Cowork sessions in Anthropic-hosted remote environments.

  - `"org_cowork_remote_enabled"`

    Running Cowork in the cloud was enabled for the organization, allowing members to run Cowork sessions in Anthropic-hosted remote environments.

  - `"org_creation_blocked"`

    Organization creation was blocked.

  - `"org_data_export_accessed"`

    Organization data export file was accessed/downloaded via signed URL.

  - `"org_data_export_completed"`

    Organization data export was completed.

  - `"org_data_export_started"`

    Organization data export was started.

  - `"org_data_residency_updated"`

    The organization's inference data residency settings were updated.

  - `"org_deleted_via_bulk"`

    Organization was deleted via bulk operation.

  - `"org_deletion_requested"`

    Organization deletion was requested.

  - `"org_directory_resync_completed"`

    Organization directory resync completed successfully.

  - `"org_directory_resync_failed"`

    Organization directory resync failed.

  - `"org_directory_resync_started"`

    Organization directory resync was started asynchronously.

  - `"org_directory_sync_activated"`

    Organization directory sync was activated.

  - `"org_directory_sync_add_initiated"`

    Organization directory sync setup was initiated.

  - `"org_directory_sync_deleted"`

    Organization directory sync was deleted.

  - `"org_discoverability_disabled"`

    Admin disabled organization discoverability.

  - `"org_discoverability_enabled"`

    Admin enabled organization discoverability.

  - `"org_discoverability_settings_updated"`

    Admin updated organization discoverability settings.

  - `"org_domain_add_initiated"`

    Organization domain verification was initiated.

  - `"org_domain_removed"`

    Organization domain was removed.

  - `"org_domain_sso_enforcement_updated"`

    A verified domain's single sign-on requirement changed, per surface.

  - `"org_domain_sso_routing_updated"`

    A verified domain's single sign-on routing was saved or changed. Lists the identity provider connections the domain's users sign in through before and after; the two lists are the same when a save changed nothing.

  - `"org_domain_verified"`

    Organization domain was verified.

  - `"org_entra_tenant_linked"`

    A Microsoft Entra tenant was linked to the organization.

  - `"org_entra_tenant_unlinked"`

    A Microsoft Entra tenant was unlinked from the organization.

  - `"org_external_key_created"`

    A CMEK external key config was created.

  - `"org_external_key_deleted"`

    A CMEK external key config was deleted.

  - `"org_external_key_updated"`

    A CMEK external key config was updated.

  - `"org_external_key_validated"`

    A CMEK external key config was validated against the customer's KMS.

  - `"org_external_storage_activated"`

    An organization activated its External Storage after the storage passed verification.

  - `"org_external_storage_created"`

    An organization registered a storage bucket it owns as External Storage.

  - `"org_external_storage_deleted"`

    An organization deleted its External Storage.

  - `"org_external_storage_draining"`

    External Storage began draining: the workspace update or archive that detached it left no workspace using it. Once that detach takes effect, no new data goes to the storage's bucket; the data already in the bucket is kept until it expires.

  - `"org_external_storage_updated"`

    An organization updated its External Storage.

  - `"org_hipaa_artifacts_terms_accepted"`

    An owner of the organization accepted the terms for using artifacts with the HIPAA configuration enabled.

  - `"org_hipaa_claude_code_cowork_restrictions_deferred"`

    The HIPAA configuration for Claude Code (local mode) and Cowork (local mode) was left off for the organization when the configuration launched, and stays off until it is applied.

  - `"org_hipaa_claude_code_cowork_restrictions_enabled"`

    The HIPAA configuration was applied to Claude Code (local mode) and Cowork (local mode) for the organization.

  - `"org_hipaa_full_configuration_enabled"`

    The unified HIPAA configuration, which extends the HIPAA configuration to unified Claude, Claude Code cloud sessions and other cloud features, was enabled for the organization.

  - `"org_hipaa_self_serve_enabled"`

    A primary owner accepted the Business Associate Agreement and enabled the HIPAA configuration for the organization through the self-serve flow.

  - `"org_idp_connection_created"`

    An identity provider connection was added to the parent organization.

  - `"org_idp_connection_deleted"`

    An identity provider connection was removed from the parent organization, along with the settings that referenced it.

  - `"org_idp_connection_updated"`

    An identity provider connection's settings were changed.

  - `"org_invite_link_disabled"`

    Organization invite link was disabled.

  - `"org_invite_link_generated"`

    Organization invite link was generated.

  - `"org_invite_link_regenerated"`

    Organization invite link was regenerated (previous link invalidated).

  - `"org_invite_viewed"`

    An organization invite was viewed.

  - `"org_invites_listed"`

    Organization invites were listed.

  - `"org_ip_restriction_created"`

    Organization IP restriction was created.

  - `"org_ip_restriction_deleted"`

    Organization IP restriction was deleted.

  - `"org_ip_restriction_updated"`

    Organization IP restriction was updated.

  - `"org_join_proposal_decided"`

    Approve or reject decision on a parent-org join proposal.

  - `"org_join_request_approved"`

    Admin approved a join request.

  - `"org_join_request_created"`

    User requested to join an organization.

  - `"org_join_request_dismissed"`

    Admin dismissed a join request.

  - `"org_join_request_instant_approved"`

    Join request was instantly approved.

  - `"org_join_requests_bulk_dismissed"`

    Admin bulk-dismissed join requests.

  - `"org_library_submission_created"`

    A member submitted one of their own skills or plugins for publication into the organization library.

  - `"org_library_submission_resolved"`

    A member's submission of a skill or plugin to the organization library was accepted or denied, or an accepted one finished publishing.

  - `"org_library_submission_withdrawn"`

    A pending submission to the organization library was withdrawn before any reviewer decided on it.

  - `"org_magic_link_second_factor_toggled"`

    Organization magic link second factor was toggled.

  - `"org_member_avatar_removed"`

    An administrator removed another member's profile picture.

  - `"org_member_invites_disabled"`

    Admin disabled member invites for the organization.

  - `"org_member_invites_enabled"`

    Admin enabled member invites for the organization.

  - `"org_members_exported"`

    Organization members list was exported as CSV.

  - `"org_model_default_updated"`

    An organization or role default model setting was changed by an administrator.

  - `"org_model_low_agentic_mode_updated"`

    An administrator turned efficient mode for unified Chat and Cowork on or off for an organization or a role.

  - `"org_model_router_updated"`

    An administrator turned the model router for unified Chat and Cowork on or off for an organization or a role.

  - `"org_office_agents_otlp_settings_updated"`

    The organization's Office agents OpenTelemetry monitoring export settings were updated.

  - `"org_parent_join_proposal_created"`

    Organization parent join proposal was created.

  - `"org_parent_search_performed"`

    Organization parent search was performed.

  - `"org_product_data_deletion_requested"`

    Deletion of a product's data for all members of the organization was requested.

  - `"org_purview_sensitivity_label_updated"`

    A Microsoft Purview sensitivity label was added to or removed from the organization's list of blocked labels.

  - `"org_security_control_attestation_updated"`

    The organization's attestation for a security control was recorded, changed, renewed or cleared by an administrator, or was ended automatically.

  - `"org_sso_add_initiated"`

    Organization SSO setup was initiated.

  - `"org_sso_connection_activated"`

    Organization SSO connection was activated.

  - `"org_sso_connection_deactivated"`

    Organization SSO connection was deactivated.

  - `"org_sso_connection_deleted"`

    Organization SSO connection was deleted.

  - `"org_sso_group_role_mappings_updated"`

    Organization SSO group role mappings were updated.

  - `"org_sso_provisioning_mode_changed"`

    Organization SSO provisioning mode was changed.

  - `"org_sso_scim_welcome_email_toggled"`

    Organization SCIM-provisioned welcome email was toggled.

  - `"org_sso_seat_tier_assignment_toggled"`

    Organization SSO seat tier assignment was toggled.

  - `"org_sso_seat_tier_mappings_updated"`

    Organization SSO seat tier mappings were updated.

  - `"org_sso_toggled"`

    Organization SSO was toggled on or off.

  - `"org_sync_deleting_synchronized_files_started"`

    Organization started deleting synchronized files.

  - `"org_sync_synchronized_files_deleted"`

    Organization synchronized files were deleted.

  - `"org_taint_added"`

    A compliance marker (taint) was added to an organization, for example the marker that records its HIPAA configuration.

  - `"org_taint_removed"`

    A compliance marker (taint) was removed from an organization.

  - `"org_user_deleted"`

    User was removed from organization.

  - `"org_user_invite_accepted"`

    Organization user invite was accepted.

  - `"org_user_invite_deleted"`

    Organization user invite was deleted.

  - `"org_user_invite_re_sent"`

    Organization user invite was re-sent.

  - `"org_user_invite_rejected"`

    Organization user invite was rejected.

  - `"org_user_invite_sent"`

    Organization user invite was sent.

  - `"org_user_left"`

    User removed themselves from organization.

  - `"org_user_shares_retained"`

    A member left or was removed from the organization while projects, skills, plugins, or chats they had shared were still shared, and those shares were kept.

  - `"org_user_trusted_devices_revoked"`

    An organization admin revoked a member's trusted devices and signed the member out of all active sessions.

  - `"org_user_viewed"`

    An organization user was viewed.

  - `"org_users_listed"`

    Organization users were listed.

  - `"org_warning_appeal_submitted"`

    A member sent Anthropic a request to review a usage policy warning.

  - `"org_work_across_apps_disabled"`

    The organization's "Let Claude work across apps" setting was turned off.

  - `"org_work_across_apps_enabled"`

    The organization's "Let Claude work across apps" setting was turned on.

  - `"org_workspace_policy_updated"`

    An organization updated its Workspace Policy. Each member is included only when the organization is enabled for it.

  - `"organization_address_updated"`

    The organization's billing or shipping address was updated.

  - `"organization_icon_deleted"`

    Organization's custom icon deleted.

  - `"organization_icon_updated"`

    Organization's custom icon uploaded or replaced.

  - `"owned_projects_access_restored"`

    Access to owned projects was restored.

  - `"parent_organization_centralized_management_enrolled"`

    A parent organization was enrolled in centralized management.

  - `"parent_organization_centralized_management_organization_updated"`

    An organization's approval of its parent organization's Centralized Management setup changed, or its administrators were reminded to approve.

  - `"parent_organization_centralized_management_setup_updated"`

    The Centralized Management setup of a parent organization changed: it was started or abandoned, its proposed administrators changed, its remaining organizations were force approved, or it completed.

  - `"parent_organization_centralized_management_unenrolled"`

    A parent organization was unenrolled from centralized management.

  - `"parent_organization_child_attached"`

    An organization was attached to a parent organization.

  - `"parent_organization_child_detached"`

    An organization was detached from its parent organization.

  - `"parent_organization_member_removed"`

    A parent-organization admin role was removed from a user.

  - `"parent_organization_member_updated"`

    A parent-organization admin role was granted or changed for a user.

  - `"parent_organization_settings_updated"`

    Parent organization settings were updated.

  - `"payment_method_removed"`

    A saved payment method was removed from the organization.

  - `"payment_method_updated"`

    The organization's default payment method was updated.

  - `"pending_share_created"`

    A pending share of a project or skill was created for an email address that is not yet an organization member.

  - `"pending_share_revoked"`

    A pending share of a project or skill was revoked before the invitee joined the organization.

  - `"phone_code_sent"`

    User requested a phone verification code.

  - `"phone_code_verified"`

    User successfully verified their phone code.

  - `"platform_agent_archived"`

    An agent was archived on the API platform.

  - `"platform_agent_created"`

    An agent was created on the API platform.

  - `"platform_agent_deleted"`

    An agent was deleted from the API platform.

  - `"platform_agent_deployment_archived"`

    An agent deployment was archived on the API platform.

  - `"platform_agent_deployment_created"`

    An agent deployment was created on the API platform.

  - `"platform_agent_deployment_deleted"`

    An agent deployment was deleted from the API platform.

  - `"platform_agent_deployment_paused"`

    An agent deployment was paused on the API platform.

  - `"platform_agent_deployment_run_triggered"`

    An agent deployment was run on demand on the API platform.

  - `"platform_agent_deployment_unpaused"`

    An agent deployment was resumed on the API platform.

  - `"platform_agent_deployment_updated"`

    An agent deployment was updated on the API platform.

  - `"platform_agent_session_archived"`

    An agent session was archived on the API platform.

  - `"platform_agent_session_created"`

    An agent session was created on the API platform.

  - `"platform_agent_session_deleted"`

    An agent session was deleted from the API platform.

  - `"platform_agent_session_resource_added"`

    A resource was attached to an agent session.

  - `"platform_agent_session_resource_deleted"`

    A resource attached to an agent session was removed.

  - `"platform_agent_session_resource_updated"`

    A resource attached to an agent session was updated.

  - `"platform_agent_session_thread_archived"`

    A thread within an agent session was archived.

  - `"platform_agent_session_updated"`

    An agent session was updated on the API platform.

  - `"platform_agent_updated"`

    An agent was updated on the API platform.

  - `"platform_api_key_created"`

    An API key was created.

  - `"platform_api_key_updated"`

    An API key was updated.

  - `"platform_app_attest_authentication"`

    An attested mobile device attempted to exchange an Apple App Attest assertion for Anthropic API credentials.

  - `"platform_billing_upgraded_to_prepaid"`

    The organization's API billing was upgraded to the prepaid plan.

  - `"platform_clearance_workspace_grant_request_cleared"`

    A workspace's clearance grant request was removed.

  - `"platform_clearance_workspace_grant_request_set"`

    A workspace's clearance grant request was created or updated.

  - `"platform_clearance_workspace_program_request_cleared"`

    A workspace's clearance program assignment was removed.

  - `"platform_clearance_workspace_program_request_set"`

    A workspace's clearance program assignment was created or updated.

  - `"platform_cost_report_viewed"`

    The cost report was viewed.

  - `"platform_dream_archived"`

    A Dream (asynchronous memory-consolidation job) was archived.

  - `"platform_dream_cancelled"`

    A Dream (asynchronous memory-consolidation job) was cancelled before it completed.

  - `"platform_dream_created"`

    A Dream (asynchronous memory-consolidation job) was created.

  - `"platform_federated_authentication"`

    A federated workload identity attempted to exchange an OIDC token for Anthropic API credentials, or an OAuth app attempted to authenticate with a token from its identity provider.

  - `"platform_federation_issuer_archived"`

    An OIDC federation issuer was archived.

  - `"platform_federation_issuer_created"`

    An OIDC federation issuer was created, registering an external identity provider that federation rules can trust for workload authentication.

  - `"platform_federation_issuer_updated"`

    An OIDC federation issuer was updated.

  - `"platform_federation_rule_archived"`

    An OIDC federation rule was archived.

  - `"platform_federation_rule_created"`

    An OIDC federation rule was created, allowing tokens from a federation issuer to authenticate as a service account, a user or an OAuth app. Rules may additionally match on token claims or a condition expression, which are not included in this event.

  - `"platform_federation_rule_updated"`

    An OIDC federation rule was updated.

  - `"platform_federation_rule_workspace_added"`

    A federation rule was enabled for a workspace.

  - `"platform_federation_rule_workspace_removed"`

    A federation rule was disabled for a workspace.

  - `"platform_file_content_downloaded"`

    Activity logged when file content is downloaded via GET /v1/files/{file_id}/content.

  - `"platform_file_deleted"`

    Activity logged when a file is deleted via DELETE /v1/files/{file_id}.

  - `"platform_file_uploaded"`

    Activity logged when a file is uploaded via POST /v1/files.

  - `"platform_google_managed_project_data_controls_updated"`

    The Google-managed data controls of a Google Cloud project were updated.

  - `"platform_memory_created"`

    An agent memory document was created.

  - `"platform_memory_deleted"`

    An agent memory document was deleted.

  - `"platform_memory_store_archived"`

    An agent memory store was archived. Archived stores reject new memory writes and cannot be attached to new sessions; deletion and redaction remain permitted for privacy scrubbing.

  - `"platform_memory_store_created"`

    An agent memory store was created.

  - `"platform_memory_store_deleted"`

    An agent memory store was deleted. Memory content removal may complete asynchronously for very large stores.

  - `"platform_memory_store_updated"`

    An agent memory store's name, description, or metadata was updated.

  - `"platform_memory_updated"`

    An agent memory document's content or path was updated.

  - `"platform_memory_version_redacted"`

    A historical version of an agent memory document was redacted. Redaction scrubs the stored content of a specific version while preserving the version's existence in the history.

  - `"platform_message_batch_deleted"`

    A Message Batch, with its results, was deleted via DELETE /v1/messages/batches/{message_batch_id}.

  - `"platform_oauth_app_client_secret_created"`

    A client secret was created for an OAuth app, so the app can authenticate with it.

  - `"platform_oauth_app_client_secret_revoked"`

    A client secret of an OAuth app was revoked, so the app can no longer authenticate with it.

  - `"platform_oauth_app_created"`

    An OAuth app was created.

  - `"platform_oauth_app_revoked"`

    An OAuth app was revoked.

  - `"platform_oauth_app_updated"`

    An OAuth app was updated.

  - `"platform_oauth_connection_granted"`

    A member of the organization approved an OAuth app's request to connect, creating a new OAuth connection.

  - `"platform_oauth_connection_revoked"`

    An OAuth connection, the consent given to an OAuth app, was revoked, so the app can no longer get new tokens through it. Not every revocation is recorded. One by the app, or by the organization that registered the app, is recorded, if at all, only in that organization.

  - `"platform_organization_created"`

    An owner of the organization created a Claude Console organization under the same parent organization.

  - `"platform_plugin_directory_submission_created"`

    A plugin directory submission was created on the API platform. A plugin directory submission is a request to list a plugin in the public plugin directory.

  - `"platform_plugin_directory_submission_deleted"`

    A plugin directory submission was deleted on the API platform.

  - `"platform_plugin_directory_submission_updated"`

    A plugin directory submission was updated on the API platform.

  - `"platform_prepaid_credits_purchased"`

    Prepaid credits were purchased for the organization.

  - `"platform_service_account_archived"`

    A service account was archived.

  - `"platform_service_account_created"`

    A service account was created.

  - `"platform_service_account_updated"`

    A service account was updated.

  - `"platform_service_account_workspace_member_added"`

    A service account was added as a member of a workspace.

  - `"platform_service_account_workspace_member_removed"`

    A service account was removed from a workspace.

  - `"platform_service_account_workspace_member_updated"`

    A service account's workspace membership role was updated.

  - `"platform_signing_key_created"`

    Activity logged when a new request-signing key is registered for the org.

  - `"platform_signing_key_deleted"`

    Activity logged when a signing key is permanently deleted.

  - `"platform_signing_key_rotated"`

    Activity logged when an in-memory signing key is rotated.

  - `"platform_skill_version_content_downloaded"`

    The content of a skill version was downloaded through the Skills API.

  - `"platform_skill_version_created"`

    Activity logged when a skill version is created via POST /v1/skills/{skill_id}/versions.

  - `"platform_skill_version_deleted"`

    Activity logged when a skill version is deleted via DELETE /v1/skills/{skill_id}/versions/{version}.

  - `"platform_spend_limit_alert_emails_updated"`

    Spend limit alert email addresses and role targets were updated for an org.

  - `"platform_spend_limit_created"`

    An org-level fixed-dollar spend limit was created.

  - `"platform_spend_limit_deleted"`

    An org-level spend limit was removed.

  - `"platform_spend_limit_updated"`

    The amount of an org-level spend limit was changed, or the limit was snoozed or its snooze was removed.

  - `"platform_telemetry_destination_auto_disabled"`

    A telemetry destination was disabled automatically after deliveries to it failed, so no telemetry is sent to it until an administrator enables it again.

  - `"platform_telemetry_destination_created"`

    A telemetry destination was registered for the organization.

  - `"platform_telemetry_destination_deleted"`

    A telemetry destination was deleted.

  - `"platform_telemetry_destination_updated"`

    A telemetry destination's configuration was updated. State changes and changes of its workspace scope (the type, or the list through an update's workspace_ids) are included; the workspaces an update took off or put on the list are also recorded as workspace_removed and workspace_added activities. Previous and current values are recorded only for the endpoint URL, the traces URL, the content mode and the workspaces type.

  - `"platform_telemetry_destination_workspace_added"`

    A workspace was added to the workspace list of a telemetry destination. When the list type is "include", the destination starts to receive the spans of that workspace; when it is "exclude", the destination stops receiving them.

  - `"platform_telemetry_destination_workspace_removed"`

    A workspace was removed from the workspace list of a telemetry destination, by a change to the list or because the destination was deleted. When the list type is "include", the destination stops receiving the spans of that workspace; when it is "exclude", the destination receives them again unless the destination was deleted.

  - `"platform_usage_report_claude_code_viewed"`

    The Claude Code usage report was viewed.

  - `"platform_usage_report_messages_viewed"`

    The messages usage report was viewed.

  - `"platform_user_profile_deleted"`

    A user profile was deleted.

  - `"platform_user_profile_google_managed_data_controls_updated"`

    The Google-managed data controls of a user profile were updated.

  - `"platform_vault_archived"`

    A vault was archived on the API platform. Credentials stored in the vault were archived with it.

  - `"platform_vault_created"`

    A vault was created on the API platform. Vaults are workspace-scoped containers that store credentials that agents use to access external tools.

  - `"platform_vault_credential_archived"`

    A vault credential was archived on the API platform.

  - `"platform_vault_credential_created"`

    A credential was added to a vault on the API platform.

  - `"platform_vault_credential_deleted"`

    A vault credential was permanently deleted on the API platform.

  - `"platform_vault_credential_updated"`

    A vault credential's settings were updated on the API platform.

  - `"platform_vault_deleted"`

    A vault was permanently deleted on the API platform. Credentials stored in the vault were deleted with it.

  - `"platform_vault_updated"`

    A vault's settings were updated on the API platform.

  - `"platform_webhook_endpoint_created"`

    A webhook endpoint was created.

  - `"platform_webhook_endpoint_deleted"`

    A webhook endpoint was deleted.

  - `"platform_webhook_endpoint_secret_updated"`

    A webhook endpoint's signing secret was rotated. The previous secret was invalidated immediately.

  - `"platform_webhook_endpoint_updated"`

    A webhook endpoint's configuration was updated.

  - `"platform_workspace_anthropic_human_review_updated"`

    The Anthropic human review setting of a workspace was enabled or disabled.

  - `"platform_workspace_archived"`

    A workspace was archived.

  - `"platform_workspace_created"`

    A workspace was created.

  - `"platform_workspace_external_storage_attached"`

    External Storage was attached to a workspace. Once the attach takes effect, the prompts and completions Anthropic retains from the workspace go to the storage's bucket.

  - `"platform_workspace_external_storage_detached"`

    External Storage was detached from a workspace, by an update that cleared or changed the workspace's storage, or by archiving the workspace.

  - `"platform_workspace_inference_data_retention_disabled"`

    The zero data retention override was disabled for a workspace.

  - `"platform_workspace_inference_data_retention_enabled"`

    The zero data retention override was enabled for a workspace.

  - `"platform_workspace_member_added"`

    A member was added to a workspace.

  - `"platform_workspace_member_removed"`

    A member was removed from a workspace.

  - `"platform_workspace_member_updated"`

    A workspace member was updated.

  - `"platform_workspace_member_viewed"`

    A workspace member was viewed.

  - `"platform_workspace_members_listed"`

    Workspace members were listed.

  - `"platform_workspace_rate_limit_deleted"`

    A workspace rate limit was deleted.

  - `"platform_workspace_rate_limit_updated"`

    A workspace rate limit was created or updated.

  - `"platform_workspace_updated"`

    A workspace was updated.

  - `"platform_workspace_user_profile_attached"`

    A user profile was attached to a workspace, so that inference requests served by the workspace must name that profile.

  - `"plugin_installation_preference_updated"`

    An org admin changed the installation preference for a plugin.

  - `"prepaid_auto_recharge_disabled"`

    Auto-recharge was disabled for API prepaid org.

  - `"prepaid_auto_recharge_updated"`

    Auto-recharge settings were updated for API prepaid org.

  - `"prepaid_extra_usage_auto_reload_disabled"`

    Prepaid usage credit auto-reload was disabled.

  - `"prepaid_extra_usage_auto_reload_enabled"`

    Prepaid usage credit auto-reload was enabled.

  - `"prepaid_extra_usage_auto_reload_settings_updated"`

    Prepaid usage credit auto-reload settings were updated.

  - `"primary_owner_transferred"`

    Primary owner role was transferred to another org member.

  - `"rbac_role_assigned"`

    Admin assigned an RBAC custom role to a principal.

  - `"rbac_role_created"`

    Admin created an RBAC custom role.

  - `"rbac_role_deleted"`

    Admin deleted an RBAC custom role.

  - `"rbac_role_grant_updated"`

    Admin requested a capability grant for an RBAC custom role, or removed it.

    Records the admin's change to the role. Whether the grant is currently in
    effect on the role is reported separately.

  - `"rbac_role_permission_added"`

    A permission was added to an RBAC custom role.

    A request records one activity per permission it asks to add, including any
    the role already had, so a retry still leaves a complete audit record.

  - `"rbac_role_permission_removed"`

    A permission was removed from an RBAC custom role.

    A request records one activity per permission it asks to remove, including
    any the role already lacked, so a retry still leaves a complete audit
    record.

  - `"rbac_role_unassigned"`

    Admin unassigned an RBAC custom role from a principal.

  - `"rbac_role_updated"`

    Admin updated an RBAC custom role.

  - `"role_assignment_granted"`

    Role assignment was granted.

  - `"role_assignment_revoked"`

    Role assignment was revoked.

  - `"scim_user_created"`

    A SCIM user was provisioned.

  - `"scim_user_deleted"`

    A SCIM user was deleted.

  - `"scim_user_updated"`

    A SCIM user was updated.

  - `"scoped_api_key_deleted"`

    A scoped API key was deleted.

  - `"scoped_api_key_updated"`

    A scoped API key was renamed or its activation state changed.

  - `"seat_tier_changes_cancelled"`

    Scheduled seat tier downgrades were cancelled.

  - `"seat_tiers_purchased"`

    Seat tiers were purchased or upgraded on a subscription.

  - `"service_created"`

    Activity logged when an org service is explicitly created.

  - `"service_deleted"`

    Activity logged when an org service is deleted.

  - `"service_key_created"`

    Activity logged when a new org service key is created.

  - `"service_key_revoked"`

    Activity logged when an org service key is revoked.

  - `"session_revoked"`

    User revoked a specific session.

  - `"session_share_accessed"`

    Session share was accessed.

  - `"session_share_created"`

    Session share was created.

  - `"session_share_revoked"`

    Session share was revoked.

  - `"slack_workspace_claim_revoked"`

    A Slack workspace or Enterprise Grid organization was disconnected from the organization for Claude in Slack.

  - `"slack_workspace_claimed"`

    A Slack workspace or Enterprise Grid organization was connected to the organization for Claude in Slack.

  - `"social_login_succeeded"`

    A user successfully signed in with a social identity provider (Google, Apple, or Microsoft).

  - `"sso_login_failed"`

    An SSO sign-in attempt failed.

  - `"sso_login_initiated"`

    A user started an SSO sign-in flow.

  - `"sso_login_succeeded"`

    A user successfully signed in with SSO.

  - `"sso_second_factor_magic_link"`

    SSO second factor magic link was used.

  - `"step_up_authentication_failed"`

    An additional identity check failed.

  - `"step_up_authentication_succeeded"`

    The user completed an additional identity check to confirm a sensitive action.

  - `"step_up_credential_enrolled"`

    A user enrolled a passkey for confirming sensitive actions on their account.

  - `"step_up_credential_revoked"`

    A passkey for confirming sensitive actions was removed from a user's account.

  - `"subscription_cancellation_scheduled"`

    Subscription cancellation was scheduled at end of billing period.

  - `"subscription_quantity_updated"`

    Contracted subscription seat quantity was updated.

  - `"subscription_renewed"`

    A subscription was renewed.

  - `"subscription_resumed"`

    A scheduled subscription cancellation was reversed.

  - `"subscription_started"`

    A new subscription was created (Team or Enterprise).

  - `"subscription_upgraded"`

    Subscription plan was upgraded (e.g. Team to Enterprise).

  - `"trusted_device_credential_rotated"`

    The identity-verification credential of a trusted device was rotated to a new key.

  - `"trusted_device_enrolled"`

    A device was enrolled as a trusted device for the user's account. Trusted devices can be used to confirm the user's identity for sensitive actions.

  - `"trusted_device_revoked"`

    A trusted device was removed from the user's account.

  - `"tunnel_archived"`

    An MCP tunnel was archived.

  - `"tunnel_certificate_added"`

    An inner-TLS CA certificate was added to a tunnel.

  - `"tunnel_certificate_revoked"`

    An inner-TLS CA certificate was revoked from a tunnel.

  - `"tunnel_created"`

    An MCP tunnel was created.

  - `"tunnel_token_minted"`

    An access token for MCP tunnels was created.

  - `"tunnel_token_revealed"`

    The Cloudflare connector secret for a tunnel was revealed to the caller.

  - `"tunnel_token_revoked"`

    An access token for MCP tunnels was revoked.

  - `"tunnel_token_rotated"`

    The Cloudflare connector secret for a tunnel was rotated.

    `tunnel_token_id` is the id of the *newly-issued* token. The previous
    token is invalidated by the rotation and its id is not recorded here.

  - `"two_step_verification_method_added"`

    A two-step verification method was added to a user's account.

  - `"two_step_verification_method_removed"`

    A two-step verification method was removed from a user's account.

  - `"user_consent_recorded"`

    User granted a consent for a specific entity (e.g. consumer health consent for an MCP server).

  - `"user_consent_revoked"`

    User revoked a previously granted consent for a specific entity.

  - `"user_logged_out"`

    A user signed out of one or all sessions.

  - `"verification_evidence_submitted"`

    Verification evidence was submitted for an organization's verification.

  - `"verification_portal_account_linked"`

    An account was linked to the organization in the Verification Portal.

  - `"verification_portal_account_unlinked"`

    An account that had been linked in the Verification Portal was unlinked from the organization.

  - `"verification_program_application_created"`

    An organization applied to a verification program.

  - `"verification_program_role_invite_sent"`

    A person was invited by email to hold a role in the organization's verification program.

  - `"workspace_member_spend_limit_created"`

    A per-member or workspace-default Claude Code spend limit was created.

  - `"workspace_member_spend_limit_deleted"`

    A per-member or workspace-default Claude Code spend limit was deleted.

  - `"workspace_member_spend_limit_updated"`

    A per-member Claude Code spend limit amount was updated.

  - `"workspace_spend_limit_alert_emails_updated"`

    Spend limit alert email recipients were updated for a workspace.

  - `"workspace_spend_limit_created"`

    A workspace-level API spend limit was created.

  - `"workspace_spend_limit_deleted"`

    A workspace-level API spend limit was deleted.

  - `"workspace_spend_limit_updated"`

    The amount of a workspace-level API spend limit was changed.

- `"actor_ids[]": optional array of string`

  Filter activities by actor IDs (currently only `user_...` IDs are supported). Enumerate IDs via `GET /v1/compliance/organizations/{org_uuid}/users`.

- `after_id: optional string`

  Pagination cursor for retrieving the next page of results. To paginate, pass the `last_id` value from the most recent response. Clients should treat this value as an opaque string and not attempt to parse or interpret its contents, as the format may change without notice.

- `before_id: optional string`

  Pagination cursor for retrieving the previous page of results. To paginate, pass the `first_id` value from the most recent response. Clients should treat this value as an opaque string and not attempt to parse or interpret its contents, as the format may change without notice.

- `created_at: optional object`

  - `gt: optional string`

    Filter activities created after this time (RFC 3339 format)

    format: date-time

  - `gte: optional string`

    Filter activities created at or after this time (RFC 3339 format)

    format: date-time

  - `lt: optional string`

    Filter activities created before this time (RFC 3339 format)

    format: date-time

  - `lte: optional string`

    Filter activities created at or before this time (RFC 3339 format)

    format: date-time

- `"exclude_activity_types[]": optional array of "abuse_decision_received" or "account_deleted" or "account_migration_completed" or 711 more`

  Exclude activities of these types. Cannot be combined with `activity_types[]`.

  - `"abuse_decision_received"`

    An external anti-abuse service reported a consequential decision about a sign-in or sign-up attempt.

  - `"account_deleted"`

    User-initiated self-service account deletion.

  - `"account_migration_completed"`

    A personal Claude account's migration into the organization finished: the migrated data is now part of the organization.

  - `"account_migration_failed"`

    A personal Claude account's migration into the organization did not complete.

  - `"account_migration_started"`

    A personal Claude account began migrating into the organization: its data, including conversations, projects and files, is being moved from the member's personal account into this organization.

  - `"admin_api_key_created"`

    An admin API key was created.

  - `"admin_api_key_deleted"`

    An admin API key was deleted.

  - `"admin_api_key_updated"`

    An admin API key was updated (renamed or activated/deactivated).

  - `"admin_connector_request_resolved"`

    Admin approved or dismissed pending member requests to enable an MCP connector.

  - `"admin_request_created"`

    Admin request created by an org member (seat upgrade, role upgrade, limit increase, join org, end-user invite).

  - `"admin_request_resolved"`

    A member's request for admin action, such as a request for the Developer role, was approved or dismissed. Recorded even when the decision changed nothing else about the member.

  - `"admin_setup_checklist_step_delegated"`

    A step of the Claude Enterprise admin setup checklist was delegated to a teammate — an organization member, or an email address that has not joined the organization yet — replacing any earlier delegation of that step.

  - `"admin_setup_checklist_step_delegation_cancelled"`

    The delegation of a Claude Enterprise admin setup checklist step was cancelled.

  - `"age_verified"`

    User age was verified.

    This activity type is retired: this feed no longer records age
    verifications. Activities of this type recorded earlier are still returned.

  - `"anonymous_mobile_login_attempted"`

    Anonymous mobile login was attempted.

  - `"anthropic_access"`

    An Anthropic employee accessed customer data under a permitted access reason.

  - `"api_key_created"`

    Activity logged when a new API key is created.

  - `"apple_watch_login_succeeded"`

    A user's Apple Watch was signed in to Claude through the Claude app on their iPhone.

  - `"audit_log_export_accessed"`

    Audit log export file was accessed/downloaded via signed URL.

  - `"audit_log_export_started"`

    Audit log export was initiated.

  - `"billing_detail_updated"`

    One of the organization's billing details was changed (a value was set or removed, or a change Anthropic proposed was accepted or declined); the value itself is not included.

  - `"billing_emails_updated"`

    The organization's billing email recipients were updated.

  - `"ccr_agent_created"`

    A Claude Code agent was created.

  - `"ccr_agent_deleted"`

    A Claude Code agent was deleted.

  - `"ccr_agent_proxy_anthropic_oidc_token_exchanged"`

    The Claude Code agent proxy exchanged a minted identity token for short-lived credentials in the organization's own cloud. Recorded for exchange targets only (such as "aws" and "gcp"; the "direct" target has no exchange step). One event is recorded per exchange call; a request served from the proxy's exchanged-credential cache does not exchange again and is not recorded here. Per-request detail for traffic the credentials were injected into is available in the agent proxy network events.

  - `"ccr_agent_proxy_anthropic_oidc_token_minted"`

    The Claude Code agent proxy minted a short-lived identity token for an anthropic_oidc credential. One event is recorded per fresh token issuance; a request served from the proxy's short-lived token cache does not mint a new token and is not recorded here. Per-request detail for traffic the credential was injected into is available in the agent proxy network events.

  - `"ccr_agent_proxy_credential_created"`

    A Claude Code agent proxy credential was created. Credentials hold the secrets the agent proxy injects into requests Claude Code sessions send to approved external services; each credential belongs to an agent proxy profile. Audit events carry only credential names and settings, never the secret material itself.

  - `"ccr_agent_proxy_credential_deleted"`

    A Claude Code agent proxy credential was deleted. Its secret material was removed and can no longer be sent to any host.

  - `"ccr_agent_proxy_credential_rotated"`

    A Claude Code agent proxy credential's secret material was replaced. The replacement keeps the same name, profile, and allowed hosts under a new credential identifier, and everything that referenced the old credential now uses the replacement.

  - `"ccr_agent_proxy_credential_updated"`

    A Claude Code agent proxy credential's settings were updated. Only the display name and the allowed host patterns can be updated; the secret material can only be replaced through a rotation.

  - `"ccr_agent_proxy_destination_created"`

    An agent proxy destination was created: a server to which a rule can send a session's allowed outbound requests in place of the host each request names.

  - `"ccr_agent_proxy_destination_deleted"`

    An agent proxy destination was deleted.

  - `"ccr_agent_proxy_network_events_listed"`

    A Claude Code network activity export was accessed for the given hour.

  - `"ccr_agent_proxy_profile_bound"`

    A Claude Code agent proxy profile was bound to a scope, applying its policy to Claude Code sessions in that scope.

  - `"ccr_agent_proxy_profile_created"`

    A Claude Code agent proxy profile was created. Agent proxy profiles are named, reusable bundles of access policy that administrators bind to parts of the organization.

  - `"ccr_agent_proxy_profile_deleted"`

    A Claude Code agent proxy profile was deleted, removing its policy from everything it was bound to.

  - `"ccr_agent_proxy_profile_unbound"`

    A Claude Code agent proxy profile was unbound from a scope, removing its policy from Claude Code sessions in that scope.

  - `"ccr_agent_proxy_profile_updated"`

    A Claude Code agent proxy profile's configuration was updated.

  - `"ccr_agent_proxy_provisioning_credential_rejected"`

    An organization owner rejected a credential that a teammate submitted via an agent proxy provisioning link: the credential and its disabled rule were deleted and the link was revoked. The actor is the owner; the submitter is recorded for attribution.

  - `"ccr_agent_proxy_provisioning_link_enabled"`

    An organization owner enabled a credential that a teammate submitted via an agent proxy provisioning link: the disabled rule created at submission was switched to enforce, so the credential now takes traffic. The actor is the owner; the submitter is the actor on the prior ccr_agent_proxy_provisioning_link_submitted event.

  - `"ccr_agent_proxy_provisioning_link_generated"`

    An organization owner generated a one-time agent proxy credential provisioning link so a teammate can submit a credential into the target agent proxy profile without holding the owner role.

  - `"ccr_agent_proxy_provisioning_link_revoked"`

    An organization owner revoked an unfilled agent proxy provisioning link.

  - `"ccr_agent_proxy_provisioning_link_submitted"`

    A teammate submitted a credential via an agent proxy provisioning link. The credential and a disabled rule are created; the credential takes traffic only after an organization owner enables the submitted credential. This event records the link-mediated lifecycle; the credential itself additionally emits ccr_agent_proxy_credential_created.

  - `"ccr_agent_proxy_rule_created"`

    An agent proxy rule was created. A rule decides what happens to a session's outbound requests that match it.

  - `"ccr_agent_proxy_rule_deleted"`

    An agent proxy rule was deleted.

  - `"ccr_agent_proxy_rule_updated"`

    An agent proxy rule was updated. An update replaces everything the rule matches and does, so the host name patterns here are the rule's complete set after the update.

  - `"ccr_agent_slack_access_scope_created"`

    A Claude Code agent was granted access to read or write in an additional Slack channel beyond the one it is assigned to.

  - `"ccr_agent_slack_access_scope_deleted"`

    A Claude Code agent's access to an additional Slack channel was revoked.

  - `"ccr_agent_slack_binding_created"`

    A Claude Code agent was assigned to a Slack channel or workspace as its dedicated agent.

  - `"ccr_agent_slack_binding_deleted"`

    A Claude Code agent's assignment to a Slack channel or workspace was removed.

  - `"ccr_agent_updated"`

    A Claude Code agent's configuration was updated. Also emitted with updated_fields ["is_virtual"] alone when an auto-provisioned agent is promoted to a configured one, whether by an update request targeting it or by binding an agent proxy profile to it.

  - `"ccr_channel_manager_added"`

    An org owner/admin assigned an organization member to manage the Claude-in-Slack configuration of one Slack channel.

  - `"ccr_channel_manager_removed"`

    An org owner/admin removed an organization member's assignment to manage the Claude-in-Slack configuration of one Slack channel.

  - `"ccr_cross_session_message_accepted"`

    A message from one of a user's Claude Code cloud sessions was accepted into another of the same user's sessions that requires a trusted device. A cloud session has no device, so the server checked that the sending session requires a trusted device too. The message text is not recorded.

  - `"ccr_role_channel_assignment_deleted"`

    CcrRoleChannelAssignmentDeleted is emitted when an org owner/admin removes an RBAC role's channel assignment row (the role reverts to granting zero channels).

  - `"ccr_role_channel_assignment_updated"`

    CcrRoleChannelAssignmentUpdated is emitted when an org owner/admin sets or replaces the list of Slack channels an RBAC role's holders may configure via the delegated Claude-in-Slack channel-manage surface.

  - `"ccr_routine_tags_updated"`

    The tags on a Claude Code routine (also called a scheduled task in the apps) were changed: a value was set or changed for some tag keys, or removed for others.

  - `"ccr_session_created"`

    A Claude Code session was created. A session is one coding interaction with Claude.

  - `"ccr_session_deleted"`

    A Claude Code session was deleted.

  - `"ccr_session_feedback_submitted"`

    A user sent feedback on a Claude Code session to Anthropic with part of the session's transcript, or with the ID of a model response in it; not every such report produces this activity.

  - `"ccr_session_file_added"`

    A user added a file to a Claude Code session; not every file added to a session produces this activity.

  - `"ccr_session_tags_updated"`

    The tags on a Claude Code session were changed: a value was set or changed for some tag keys, or removed for others.

  - `"ccr_session_updated"`

    A Claude Code session's settings were updated.

  - `"ccr_slack_channel_joined"`

    Claude's Slack app joined a public Slack channel at an organization administrator's request.

  - `"claude_artifact_access_failed"`

    An attempt to access an artifact failed.

  - `"claude_artifact_commented"`

    Comment activity on a published artifact: a comment was added, a thread's resolved state was changed, or a thread was deleted. The actor is the user who performed the action; the comment text itself is stored with the artifact and is not part of this record.

  - `"claude_artifact_comments_viewed"`

    An artifact's comments were viewed.

  - `"claude_artifact_connector_share_created"`

    A member turned on Live sharing for one of their connectors on an artifact. The calls they approved run with their access when other people view the artifact, as the organization's sharing settings allow. Results can be saved in the artifact.

  - `"claude_artifact_connector_share_revoked"`

    A member's share of a connector (MCP server) on an artifact was revoked, so the artifact no longer runs that connector's calls with the member's access; the actor is whoever revoked it, or the system when the sharing member was found to have view access only. A share can also stop working, for a time or for good, with no such record: for example when the artifact is deleted (see claude_published_artifact_deleted), when the member removes the connector or their account is removed, when the sharing member has not opened the artifact for a long time, when the sharing member no longer has direct access to the artifact, or when an administrator turns Live sharing off.

  - `"claude_artifact_created"`

    An artifact was created.

  - `"claude_artifact_duplicated"`

    A user duplicated an artifact they could view into a new artifact that they own. The actor is the user who created the copy; the source artifact is not modified.

  - `"claude_artifact_exported"`

    A person exported a Claude Docs document from its page on claude.ai, saved a file from an artifact's page, or sent a Claude Docs, Sheets or Slides file to Google Drive, or Claude or an artifact's code exported a document through the Claude Docs connector; one export can record more than one activity, and some exports by an artifact's code are not recorded.

  - `"claude_artifact_external_sharing_permission_updated"`

    An organization admin allowed one artifact to be shared outside the organization by link while the organization-wide external sharing setting was off, or revoked that permission.

  - `"claude_artifact_folder_created"`

    A folder for artifacts was created, inside another folder or in none.

  - `"claude_artifact_folder_moved"`

    A folder for artifacts was moved into, out of or between other folders, by its owner or by someone else, whether or not a folder is shared; the artifacts and folders inside it moved with it and were not recorded as moves of their own.

  - `"claude_artifact_invite_accepted"`

    Someone outside the organization signed in with a verified account and accepted an invitation to an artifact, and can now open it; recorded in the artifact owner's organization. The person who accepted is identified by `invitee_user_id`.

  - `"claude_artifact_invite_created"`

    A member invited (or re-invited) an email address outside the organization to an artifact; recorded in the artifact owner's organization with the inviting member as the actor.

  - `"claude_artifact_invite_revoked"`

    A member withdrew an invitation to an artifact for someone outside the organization, removing any access that invitation had granted; recorded in the artifact owner's organization with that member as the actor.

  - `"claude_artifact_invite_role_updated"`

    A member changed the access level of an email invitation to an artifact for someone outside the organization, whether the invitation was still pending or had been accepted; recorded in the artifact owner's organization with that member as the actor.

  - `"claude_artifact_listing_lock_updated"`

    An organization admin locked an artifact as unlisted, so that its owner cannot list it again, or removed the lock. A lock does not change who can open the artifact.

  - `"claude_artifact_moved"`

    An artifact was moved into, out of or between folders, by its owner or by someone else, whether or not a folder is shared; an artifact that leaves its folder as part of another event, such as its own deletion or the erasure of an account, might not be recorded as a move.

  - `"claude_artifact_organization_pin_updated"`

    An artifact was pinned so that members see it first among the organization's shared artifacts, or the pin was removed. Pinning does not change who can open the artifact.

  - `"claude_artifact_partner_send_requested"`

    A member used "Send to" on an artifact to ask Claude to make a copy in a partner application, whether or not Claude made it; the member's Claude app reports these requests, and some may not be recorded.

  - `"claude_artifact_published"`

    A new version of an artifact was published — for an artifact created in a chat this is the action that made it publicly viewable; for an artifact created outside a chat it is recorded when the artifact is saved, including saves of private artifacts and, for some artifacts, edits to stored content that make no new version, except that such edits, and automatic saves made while a person keeps editing, may be recorded periodically for that person rather than once per save; changes to who can access the artifact are recorded separately as claude_artifact_sharing_updated.

  - `"claude_artifact_sent_to_partner"`

    A member sent an export of an artifact to a partner application ("Send to …" on the artifact; a partner is a third-party application listed in Claude's connector directory): a file exported from the artifact was made available over a temporary link for the chosen partner to fetch. One activity is recorded per send, in the artifact owner's organization with the sending member as actor, whether or not the partner then retrieved the file; the partner's own import of the file is not part of this record. The file's name and contents are not recorded.

  - `"claude_artifact_sharing_updated"`

    An artifact's sharing settings were updated.

  - `"claude_artifact_type_default_updated"`

    An organization's default artifact for an artifact type (for example, its default design system) was set or cleared. Neither artifact named is itself modified.

  - `"claude_artifact_type_pin_updated"`

    An artifact was pinned or unpinned for an artifact type (for example, a design system was pinned so every member sees it in their picker). Neither artifact named is itself modified, and pinning does not change who can open it.

  - `"claude_artifact_viewed"`

    An artifact was viewed.

  - `"claude_chat_access_failed"`

    A user was denied access to a Claude.ai chat conversation.

  - `"claude_chat_created"`

    User created a chat.

  - `"claude_chat_deleted"`

    A Claude.ai chat conversation was deleted.

  - `"claude_chat_deletion_failed"`

    A request to delete a Claude.ai chat conversation failed.

  - `"claude_chat_settings_updated"`

    User updated the settings for a conversation.

  - `"claude_chat_snapshot_created"`

    User created/shared a chat snapshot.

  - `"claude_chat_snapshot_deleted"`

    User deleted/unshared a chat snapshot.

  - `"claude_chat_snapshot_viewed"`

    User viewed a chat snapshot (authenticated or public/unauthenticated).

  - `"claude_chat_sync_source_created"`

    A sync source was connected for syncing external content into Claude chats.

  - `"claude_chat_sync_source_deleted"`

    A sync source was disconnected from Claude chats.

  - `"claude_chat_sync_source_updated"`

    A Claude chat sync source's configuration was updated.

  - `"claude_chat_tags_updated"`

    The tags on a chat were changed: a value was set or changed for some tag keys, or removed for others.

  - `"claude_chat_updated"`

    A chat's metadata, such as its name or model, was updated.

  - `"claude_chat_viewed"`

    A user viewed a Claude.ai chat conversation.

  - `"claude_code_approvals_org_policy_updated"`

    An admin changed the organization policy setting of Claude Approvals for one GitHub organization: whether its policy applies, or which repository holds it.

  - `"claude_code_approvals_org_settings_updated"`

    Claude Approvals was set to on or off for the whole Claude organization. When the actor is a person, that person set it in the organization's settings. With a `system_actor`, a policy file in one of the organization's repositories turned it on. With an `anthropic_actor`, Anthropic staff turned it off. These last two happen only where the organization had no saved value.

  - `"claude_code_credential_revoked"`

    A Claude Code credential (runner pool key, agent proxy key, runner token, or session token) was revoked. The credential itself is never recorded.

  - `"claude_code_review_config_updated"`

    Claude Code Review configuration was enabled/disabled for an org.

  - `"claude_code_review_promo_enrolled"`

    An organization admin enrolled the organization in a Claude Code Review promotion, for example by claiming promotional credits.

  - `"claude_code_review_repository_added"`

    A repository was added to org-level Claude Code Review configuration.

  - `"claude_code_review_repository_removed"`

    A repository was removed from org-level Claude Code Review configuration.

  - `"claude_code_review_repository_updated"`

    A Claude Code Review repository configuration was updated.

  - `"claude_code_runner_deleted"`

    A self-hosted runner was forcibly removed from its pool. Sessions assigned to the runner were returned to the pool queue, unless a session had already been requeued repeatedly, in which case it was marked stuck instead of being requeued again.

  - `"claude_code_runner_pool_created"`

    A self-hosted runner pool for Claude Code was created.

  - `"claude_code_runner_pool_deleted"`

    A self-hosted runner pool was deleted.

  - `"claude_code_runner_pool_proxy_key_minted"`

    An administrator minted an agent proxy key for a self-hosted runner pool: a key a customer-run agent proxy trades for short-lived proxy tokens. It cannot register runners. The key itself is never recorded.

  - `"claude_code_runner_pool_secret_minted"`

    A registration key for a self-hosted runner pool was minted. Runners present this key to join the pool. The key itself is never recorded.

  - `"claude_code_runner_pool_session_queue_updated"`

    An admin changed a session's position in its self-hosted runner pool's queue: requeued it onto a different runner, dismissed it from the queue, or re-admitted it for another runner provisioning attempt.

  - `"claude_code_runner_pool_updated"`

    A self-hosted runner pool's settings were updated.

  - `"claude_code_security_center_config_updated"`

    Claude Code Security Center scanning was enabled/disabled for an org.

  - `"claude_code_security_scan_cancelled"`

    In-flight Claude Code Security scans were cancelled for a project.

  - `"claude_code_security_scan_created"`

    A Claude Code Security scan was started.

  - `"claude_code_security_scan_project_member_updated"`

    A person's access to a Claude Code Security scan project was granted, changed, or revoked.

  - `"claude_code_security_scan_project_updated"`

    A Claude Code Security scan project was archived, unarchived, created, or migrated to a new product experience, or a user paused the project's scheduled scanning, unpaused it, lifted a billing pause on it, or changed the project's settings.

  - `"claude_code_security_scan_project_visibility_updated"`

    A Claude Code Security scan project was shared with the organization or made private.

  - `"claude_code_security_scan_run_updated"`

    A single Claude Code Security scan run was archived, unarchived, or resumed after a billing pause.

  - `"claude_code_security_scan_schedule_deleted"`

    A recurring scan schedule was deleted for a Claude Code Security project.

  - `"claude_code_security_scan_schedule_updated"`

    A recurring scan schedule was set or replaced for a Claude Code Security project.

  - `"claude_code_security_vulnerability_deleted"`

    A Claude Code Security vulnerability finding was permanently deleted.

  - `"claude_code_security_vulnerability_fix_session_created"`

    A Claude Code remediation session was created for a Claude Code Security vulnerability finding.

  - `"claude_code_security_vulnerability_updated"`

    A Claude Code Security vulnerability finding was dismissed, restored, marked fixed, or reopened.

  - `"claude_code_security_webhook_created"`

    A Claude Code Security outbound webhook was created.

  - `"claude_code_security_webhook_deleted"`

    A Claude Code Security outbound webhook was deleted.

  - `"claude_code_security_webhook_secret_updated"`

    The HMAC signing secret for a Claude Code Security webhook was rotated.

  - `"claude_code_security_webhook_updated"`

    A Claude Code Security outbound webhook was updated.

  - `"claude_code_team_memory_acl_updated"`

    An RBAC group was added to or removed from the Claude Code team-memory ACL.

  - `"claude_code_team_memory_updated"`

    Claude Code team memory shared with the organization was updated.

  - `"claude_code_team_onboarding_guide_updated"`

    A Claude Code team onboarding guide was created, updated, or deleted.

  - `"claude_code_usage_data_deleted"`

    All of the organization's Claude Code usage data was deleted from its usage analytics.

  - `"claude_code_user_marketplaces_updated"`

    A user's Claude Code plugin marketplace selections were updated on Anthropic servers.

  - `"claude_code_user_memory_updated"`

    A user's synced private Claude Code memory was updated or deleted on Anthropic servers.

  - `"claude_code_user_plugins_updated"`

    A user's Claude Code plugin selections — which plugins are installed and enabled — were updated on Anthropic servers.

  - `"claude_code_user_settings_updated"`

    A user's synced Claude Code settings were updated or deleted on Anthropic servers.

  - `"claude_command_created"`

    Command was created.

  - `"claude_command_deleted"`

    Command was deleted.

  - `"claude_command_replaced"`

    Command was replaced.

  - `"claude_desktop_deployment_configuration_updated"`

    An administrator created or replaced the organization's Claude Desktop deployment configuration, which tells members' desktop apps which inference provider to use and which desktop policies apply; the event records the resulting provider, status and version, which endpoint settings changed and the host names they pointed at before and after, which settings that run or read something on members' machines changed, and which non-URL provider / project / account / client settings changed -- not the configuration content.

  - `"claude_directory_case_created"`

    A member of the organization opened a case in the Claude directory, such as a request for Verified status or an appeal of a directory decision.

  - `"claude_directory_case_replied"`

    A member of the organization replied to one of the organization's open cases in the Claude directory.

  - `"claude_directory_domain_added"`

    An organization added a domain name it intends to prove it controls; this is separate from the organization's email domains.

  - `"claude_directory_domain_checked"`

    A check was made of whether an organization controls a domain name it added; this is separate from the organization's email domains.

  - `"claude_directory_domain_removed"`

    An organization removed a domain name it had added; this is separate from the organization's email domains. Also recorded when an organization adds again a domain name that it did not prove in the time allowed: the name is removed and added anew, so a `claude_directory_domain_added` record for the same name is created just after this one.

  - `"claude_enterprise_upgrade_credit_updated"`

    An organization admin cancelled, or turned back on, the monthly usage credit the organization receives for upgrading from the Team plan to the Enterprise plan, together with the recurring monthly charge that accompanies it.

  - `"claude_file_access_failed"`

    A user was denied access to a file in Claude.ai.

  - `"claude_file_deleted"`

    A file was deleted.

  - `"claude_file_exported"`

    A file was exported from Claude to an external storage destination, or a person used a Claude app to download a file from the sandbox of a chat, their own or one shared with them. Downloading several files at once is one activity. A file downloaded by its file ID is recorded as `claude_file_viewed` instead.

  - `"claude_file_imported"`

    Claude downloaded a file, or part of one, from a connector.

  - `"claude_file_text_extracted"`

    Text was extracted from a file that a user added, and the file had a Microsoft Purview sensitivity label.

  - `"claude_file_uploaded"`

    A file was uploaded.

  - `"claude_file_viewed"`

    A user viewed a file in Claude.ai.

  - `"claude_gdrive_integration_created"`

    A Google Drive integration was enabled for the organization.

  - `"claude_gdrive_integration_deleted"`

    A Google Drive integration was disabled for the organization.

  - `"claude_gdrive_integration_updated"`

    A Google Drive integration's configuration was updated.

  - `"claude_github_integration_created"`

    A GitHub integration was enabled for the organization.

  - `"claude_github_integration_deleted"`

    A GitHub integration was disabled for the organization.

  - `"claude_github_integration_updated"`

    A GitHub integration's configuration was updated.

  - `"claude_insights_attribution_setting_updated"`

    An organization admin set the organization's setting that allows Smart Reports to be opened in the rendering that attributes findings to individual, identified members (off: no member can open that rendering). Every write is recorded, so the two values are equal when the setting was written with the value it already had.

  - `"claude_insights_report_archived"`

    A Smart Report was archived, hiding it from the organization's default report list, by an organization admin or by the delegate who ran it (a member the organization allowed to run reports on a limited scope).

  - `"claude_insights_report_attribution_viewed"`

    A Smart Report was viewed or downloaded with its usage findings attributed to individual, identified members of the organization (rather than in the default rendering, which identifies no member), one session it lists was inspected from that attributed rendering, or an organization admin was shown which members one of its recommendations suggests.

  - `"claude_insights_report_deleted"`

    An archived Smart Report was permanently deleted, by an organization admin or by the delegate who ran it (a member the organization allowed to run reports on a limited scope): its document was removed; purge_confirmed says whether it was also removed from the organization's report list.

  - `"claude_insights_report_feedback_submitted"`

    Feedback was submitted on a Smart Report by an organization admin, by the delegate who ran it (a member the organization allowed to run reports on a limited scope), or by a member it was shared with. The event records which report was rated, not the ratings themselves or the member's written comment.

  - `"claude_insights_report_renamed"`

    A Smart Report was renamed, by an organization admin or by the delegate who ran it (a member the organization allowed to run reports on a limited scope).

  - `"claude_insights_report_sharing_updated"`

    An organization admin, or the delegate who ran the report (a member the organization allowed to run reports on a limited scope), changed who a Smart Report is shared with: the organization members who may open the report by link, and whether they may open the rendering that attributes findings to individual members.

  - `"claude_insights_report_template_created"`

    An organization admin saved a new Smart Reports template that reports can be started from.

  - `"claude_insights_report_template_deleted"`

    An organization admin permanently deleted one of the organization's Smart Reports templates; reports already started from it are kept.

  - `"claude_insights_report_template_updated"`

    An organization admin saved changes to one of the organization's Smart Reports templates.

  - `"claude_insights_report_triggered"`

    A Smart Report was triggered by an organization admin, or by a delegate: a member the organization allowed to run reports on a limited scope. A Smart Report is an aggregate analysis of the organization's usage over a date range, optionally scoped to one or more directory groups, to a directory attribute's values, or to product surfaces.

  - `"claude_insights_report_unarchived"`

    An archived Smart Report was restored to the organization's default report list, by an organization admin or by the delegate who ran it (a member the organization allowed to run reports on a limited scope).

  - `"claude_insights_report_viewed"`

    A Smart Report was viewed or downloaded in its default rendering, which identifies no member of the organization (viewing or downloading the rendering that attributes findings to individual members is recorded as a separate activity).

  - `"claude_insights_resource_access_updated"`

    Which directory groups, or which values of one directory attribute, a member may run Smart Reports on (the member's delegated scope) changed: an organization admin set or revoked it, or Smart Reports itself (a system actor) revoked it when the member left the organization.

  - `"claude_organization_settings_updated"`

    Organization settings were updated.

  - `"claude_plugin_archive_accessed"`

    A version archive of a member-owned plugin, containing that member's own files, was downloaded.

  - `"claude_plugin_created"`

    Plugin was created.

  - `"claude_plugin_deleted"`

    Plugin was deleted.

  - `"claude_plugin_disabled"`

    User disabled a plugin for their account.

  - `"claude_plugin_downloaded"`

    The archive of the plugin version a member was served was downloaded to install or update the plugin in one of the member's Claude apps (Claude in the browser, the Claude desktop app, Claude Code, or a cloud session). Recorded when the member explicitly installs, updates or downloads the plugin (user_action), and when a fetch creates the member's install record for the plugin — its first delivery to them, whether a background sync of a plugin distributed to them or their own first install, which then carries both records (first_delivery). A plugin the member enabled in Claude is on the feed as claude_plugin_enabled and its later delivery by a client's background sync is not recorded again; nor are re-syncs, or fetches that only display the plugin's files in the browser.

  - `"claude_plugin_enabled"`

    User enabled a plugin for their account.

  - `"claude_plugin_listed_web_request_sites_accepted"`

    The new sites in a plugin version were accepted for the organization by an admin, so Claude can reach them.

  - `"claude_plugin_replaced"`

    Plugin was replaced.

  - `"claude_plugin_security_scan_completed"`

    A security scan of a plugin completed and produced a verdict.

  - `"claude_plugin_security_scan_override_updated"`

    An administrator allowed a plugin version despite its security scan's verdict, or that allowance was revoked.

  - `"claude_plugin_served_version_updated"`

    A plugin's served version was updated: an administrator or the owner chose a version, a saved or synchronized version became the served version, or an accepted library submission was published into the plugin.

  - `"claude_plugin_updated"`

    Plugin was updated.

  - `"claude_plugin_version_created"`

    A new version of a plugin was created.

  - `"claude_project_archived"`

    A Claude project was archived.

  - `"claude_project_created"`

    A Claude project was created.

  - `"claude_project_deleted"`

    A Claude project was deleted.

  - `"claude_project_document_access_failed"`

    An attempt to access a document in a Claude project failed.

  - `"claude_project_document_bulk_deletion_audit_truncated"`

    A bulk request to delete documents from a Claude project failed with more documents requested than were individually recorded in the audit log.

  - `"claude_project_document_deleted"`

    A document was deleted from a Claude project.

  - `"claude_project_document_deletion_failed"`

    A request to delete a document from a Claude project failed.

  - `"claude_project_document_updated"`

    The content of a document in a Claude project was replaced in place.

  - `"claude_project_document_uploaded"`

    A document was uploaded to a Claude project.

  - `"claude_project_document_viewed"`

    A document in a Claude project was viewed.

  - `"claude_project_file_access_failed"`

    An attempt to access a file in a Claude project failed.

  - `"claude_project_file_bulk_deletion_audit_truncated"`

    A bulk request to delete files from a Claude project failed with more files requested than were individually recorded in the audit log.

  - `"claude_project_file_deleted"`

    A file was deleted from a Claude project.

  - `"claude_project_file_deletion_failed"`

    A request to delete a file from a Claude project failed.

  - `"claude_project_file_uploaded"`

    A file was uploaded to a Claude project.

  - `"claude_project_reported"`

    A Claude project was reported.

  - `"claude_project_sharing_updated"`

    A Claude project's sharing settings were updated.

  - `"claude_project_sync_source_created"`

    A sync source was connected to a Claude project's knowledge base.

  - `"claude_project_sync_source_deleted"`

    A sync source was disconnected from a Claude project's knowledge base.

  - `"claude_project_sync_source_updated"`

    A Claude project sync source's configuration was updated.

  - `"claude_project_tag_key_created"`

    A tag key for Claude projects, such as a cost code, was created.

  - `"claude_project_tag_key_updated"`

    A tag key for Claude projects was archived or made active again, its setting for asking for a value on new projects or for allowing or requiring the key on chats and sessions was changed, or it was switched between accepting any value and accepting only values from its list.

  - `"claude_project_tag_key_values_updated"`

    Values were added to, put back on or archived from the list of values a tag key for Claude projects accepts.

  - `"claude_project_tags_updated"`

    The tags on a Claude project were changed: a value was set or changed for some tag keys, or removed for others.

  - `"claude_project_viewed"`

    A Claude project was viewed.

  - `"claude_published_artifact_deleted"`

    A published artifact was deleted or unpublished — by its creator, by an organization admin, through the Compliance API, or by Anthropic (for example, when it was removed for a policy violation); one artifact can have more than one of these activities, such as when its deletion is retried.

  - `"claude_published_artifact_restored"`

    A published artifact that Anthropic had unpublished was made available again by Anthropic, reversing any `claude_published_artifact_deleted` activity recorded for it.

  - `"claude_pubsec_identity_configured"`

    SAML IdP configuration updated for a public sector organization.

  - `"claude_security_access_token_created"`

    A user created a personal access token for the Claude Security API.

  - `"claude_security_access_token_revoked"`

    A user revoked one of their personal access tokens for the Claude Security API. Some revocations are not recorded, such as those made outside Claude Security.

  - `"claude_security_finding_deleted"`

    A Claude Security finding was permanently deleted by a user.

  - `"claude_security_finding_updated"`

    A Claude Security finding was resolved or reopened by a user, or by an automated Claude Security process (a system actor whose service field names the process).

  - `"claude_security_knowledge_document_created"`

    A knowledge document was created in a Claude Security scan project.

  - `"claude_security_knowledge_document_deleted"`

    A knowledge document was deleted from a Claude Security scan project.

  - `"claude_security_knowledge_document_updated"`

    A Claude Security scan project's knowledge document, such as its threat model, was changed.

  - `"claude_security_knowledge_document_version_restored"`

    An earlier version of a Claude Security scan project's knowledge document, such as its threat model, was written back as the document's newest version.

  - `"claude_security_scan_project_asset_added"`

    A repository was added to a Claude Security scan project.

  - `"claude_security_scan_project_asset_removed"`

    A repository was removed from a Claude Security scan project.

  - `"claude_security_scan_project_asset_updated"`

    A repository's scan settings, such as its branch or directories, were changed in a Claude Security scan project.

  - `"claude_security_scan_project_ownership_transferred"`

    Ownership of a Claude Security scan project was transferred to a member of the organization.

  - `"claude_skill_auto_disabled"`

    A skill that had been turned on for a member automatically was turned off for them automatically, not by the member; reason says why.

  - `"claude_skill_auto_enabled"`

    A skill was turned on for a member automatically, not by the member; trigger gives the cause, such as another member sharing an eligible skill with them.

  - `"claude_skill_created"`

    Skill was created.

    For a skill that works as a plugin, claude_plugin_created is recorded
    instead.

  - `"claude_skill_deleted"`

    Skill was deleted.

    For a skill that works as a plugin, claude_plugin_deleted is recorded
    instead.

  - `"claude_skill_disabled"`

    User disabled a skill for their account.

    For a skill that works as a plugin, claude_plugin_disabled is recorded
    instead.

  - `"claude_skill_downloaded"`

    A member explicitly downloaded a skill's files to their device: the Download action in Claude, a single file saved from the skill viewer, or an install they asked one of their Claude apps for. Background syncs to the Claude apps, viewing a skill in the app and services reading a skill on the member's behalf are not recorded.

  - `"claude_skill_enabled"`

    User enabled a skill for their account.

    For a skill that works as a plugin, claude_plugin_enabled is recorded
    instead.

  - `"claude_skill_replaced"`

    Skill was replaced.

    For a skill that works as a plugin, claude_plugin_version_created is
    recorded instead.

  - `"claude_skill_security_scan_completed"`

    A security scan of a skill completed and produced a verdict.

    For a skill that works as a plugin, claude_plugin_security_scan_completed
    is recorded instead.

  - `"claude_skill_security_scan_override_updated"`

    An administrator allowed a skill version despite its security scan's verdict, or that allowance was revoked.

    For a skill that works as a plugin,
    claude_plugin_security_scan_override_updated is recorded instead.

  - `"claude_skill_served_version_updated"`

    A skill's served version, the version that members get, was updated: an administrator or the owner chose a version, a saved version became the served version, or an accepted library submission was published into the skill. A new version that is served as soon as it is saved may appear only as claude_skill_version_created.

    For a skill that works as a plugin, claude_plugin_served_version_updated is
    recorded instead.

  - `"claude_skill_version_created"`

    A new version of a skill was created.

    For a skill that works as a plugin, claude_plugin_version_created is
    recorded instead.

  - `"claude_survey_closed"`

    An organization admin closed an in-app survey before its end date, ending the collection of responses; a survey that reaches its end date records no event.

  - `"claude_survey_created"`

    An organization admin launched an in-app survey to its chosen audience, opening it immediately or at a scheduled start time.

  - `"claude_survey_deleted"`

    An organization admin permanently deleted a closed in-app survey together with every response collected for it.

  - `"claude_survey_response_submitted"`

    A member submitted their response to an in-app survey run by their organization; the record omits the response content, and a retried submission can produce more than one record for the same response.

  - `"claude_survey_responses_exported"`

    An organization admin downloaded a survey's responses as a CSV file, one row per response with the member's email address (blank if it is no longer available, for example because they left the organization), the groups, department and cost center they were invited through, the product they answered in, the submission time, and their answers.

  - `"claude_user_role_updated"`

    A user's role within the organization was changed, or the user was added to or removed from the organization.

  - `"claude_user_seat_tier_updated"`

    An organization member's seat tier was changed. A null `previous_seat_tier` means the member previously had no seat assigned; a null `current_seat_tier` means the seat was removed.

  - `"claude_user_settings_updated"`

    User updated their personal settings. Only changes to `account_advisor_memory_enabled`, `analysis_tool_enabled`, `artifacts_enabled`, `claude_code_pr_steward_enabled`, `claude_code_pr_steward_instructions`, `claude_code_workflows_enabled`, `cli_op_permissions_enabled`, `conversation_preferences`, `cowork_global_instructions`, `enabled_saffron` (memory, when saved for one organization), `google_calendar_integration_enabled`, `mcp_tools_enabled`, `past_chat_search_enabled` (when saved for one organization) and `web_search_enabled` are recorded; older events may also list other settings. The `previous_value` and `current_value` of `mcp_tools_enabled` can be null or absent, and are always null when `organization_id` is null.

  - `"cli_plugin_exec_policy_updated"`

    Admin set or cleared the per-op permission ceiling for a plugin CLI.

  - `"compliance_api_accessed"`

    Logging event auto-generated for each compliance API request.

  - `"compliance_review_case_responded"`

    A customer's response closed a review case through the Compliance API.

  - `"cowork_session_updated"`

    A Cowork session was updated.

  - `"design_project_artifact_published"`

    A Claude Design project's content was published as a claude.ai artifact, making a snapshot of one of its files viewable outside the project's sharing settings.

  - `"design_project_created"`

    A Claude Design project was created.

  - `"design_project_deleted"`

    A Claude Design project was deleted.

  - `"design_project_member_added"`

    A member was granted access to a Claude Design project.

  - `"design_project_member_removed"`

    A member's access to a Claude Design project was revoked.

  - `"design_project_member_role_updated"`

    A Claude Design project member's role was changed.

  - `"design_project_published"`

    A Claude Design template or design system was published, making it discoverable by everyone in its organization.

  - `"design_project_sharing_updated"`

    A Claude Design project's link-sharing settings were changed — who the project's link works for, and what people opening it through the link may do. Access granted to individual members is reported separately (see design_project_member_added).

  - `"design_project_statement_accepted"`

    A member at a HIPAA organization chose to move Claude Design projects to claude.ai artifacts after being shown a statement about the move.

  - `"design_project_unpublished"`

    A Claude Design template or design system was unpublished, removing it from its organization's shared gallery.

  - `"design_project_updated"`

    A Claude Design project's metadata was updated.

  - `"design_project_version_restored"`

    A Claude Design project's working tree was rolled back to a previously saved version, replacing its current files with that version's files.

  - `"design_project_viewed"`

    A Claude Design project's content was read. The surface field records which kind of read — a project open, a full-content read, a single-file read, a saved-version read, or an export request. The actor is the reader.

    This activity type is retired: project content reads are no longer
    recorded. Events of this type may still appear in feeds for reads that
    occurred while it was active.

  - `"design_systems_migration_started"`

    A member started a migration run that publishes Claude Design projects, of the types listed in project_types, as claude.ai artifacts.

  - `"design_systems_migration_stop_requested"`

    A member asked to stop a migration of Claude Design projects to claude.ai artifacts before it ended: from then on the migration starts publishing no further projects and does not interrupt any it is already publishing. Only an accepted request is recorded, and at most one for each migration.

  - `"desktop_extension_allowlisted"`

    A desktop extension was added to an org's allowlist.

  - `"desktop_extension_blocklisted"`

    A desktop extension was added to the global blocklist.

  - `"desktop_extension_deleted"`

    A desktop extension was deleted, either globally by an admin or org-scoped by an org owner.

  - `"desktop_extension_removed_from_allowlist"`

    A desktop extension was removed from an org's allowlist.

  - `"desktop_extension_unblocked"`

    A desktop extension was removed from the global blocklist.

  - `"desktop_extension_uploaded"`

    A desktop extension was uploaded, either globally by an admin or org-scoped by an org owner.

  - `"desktop_extension_version_uploaded"`

    A new version of an existing org-owned desktop extension was uploaded.

  - `"domain_claim_cancelled"`

    A pending domain claim was cancelled before it took effect, so the personal accounts on the claimed domains will no longer be migrated or deactivated at its deadline.

  - `"domain_claim_deadline_updated"`

    The migration deadline of a pending domain claim was moved to a later or an earlier date by Anthropic staff or an automated process.

  - `"domain_claim_initiated"`

    Domain capture claim initiated over personal accounts on verified domains.

  - `"end_user_invite_requested"`

    Non-admin member submitted an invite request for a new org member.

  - `"environment_archived"`

    An environment was archived.

  - `"environment_created"`

    An environment was created.

  - `"environment_deleted"`

    An environment was deleted.

  - `"environment_token_minted"`

    An environment access token, which the Claude Console calls an environment key, was generated.

  - `"environment_token_revoked"`

    An environment access token, which the Claude Console calls an environment key, was revoked.

  - `"environment_updated"`

    An environment was updated.

  - `"extra_usage_billing_enabled"`

    Usage credit billing was enabled for an organization.

  - `"extra_usage_credit_granted"`

    A promotional usage credit grant was claimed.

  - `"extra_usage_spend_limit_created"`

    Usage credit spend limit was created.

  - `"extra_usage_spend_limit_deleted"`

    Usage credit spend limit was deleted.

  - `"extra_usage_spend_limit_increase_request_approved"`

    A usage credit spend limit increase request was approved.

  - `"extra_usage_spend_limit_increase_request_denied"`

    A usage credit spend limit increase request was denied.

  - `"extra_usage_spend_limit_updated"`

    Usage credit spend limit was updated.

  - `"ghe_configuration_created"`

    Admin created a GHE configuration.

  - `"ghe_configuration_deleted"`

    Admin deleted a GHE configuration.

  - `"ghe_configuration_updated"`

    Admin updated a GHE configuration. Previous/new field pairs are recorded only for settings that changed in the update; secret credentials are never recorded, only whether they were replaced.

  - `"ghe_user_connected"`

    User connected to a GHE instance.

  - `"ghe_user_disconnected"`

    User disconnected from a GHE instance.

  - `"ghe_webhook_signature_invalid"`

    Webhook signature validation failed.

  - `"github_app_installation_linked"`

    An installation of the Claude GitHub App or the Claude Approvals GitHub App (a GitHub organization or user account where the App is installed) was linked to the organization, letting the organization's Claude Code features act on that GitHub account's repositories through it.

  - `"github_app_installation_unlinked"`

    An installation of the Claude GitHub App or the Claude Approvals GitHub App was unlinked from the organization, so the organization's Claude Code features can no longer act on that GitHub account's repositories through it.

  - `"github_app_link_allowlist_updated"`

    The organization's allowlist of GitHub accounts for the Claude GitHub App was turned on or off, or the accounts on it were changed.

  - `"github_token_import"`

    A user attempted to import a personal GitHub access token for use with Claude Code. The `result` field indicates the outcome of the import (imported, rejected, or failed).

  - `"gitlab_configuration_created"`

    An organization admin created a self-managed GitLab configuration for syncing plugin marketplaces.

  - `"gitlab_configuration_deleted"`

    An organization admin deleted a self-managed GitLab configuration.

  - `"gitlab_configuration_updated"`

    An organization admin updated a self-managed GitLab configuration. Previous/new field pairs are recorded only for settings that changed in the update; secret credentials are never recorded, only whether they were replaced.

  - `"group_created"`

    A group was created (RBAC admin or SCIM provisioning).

  - `"group_deleted"`

    A group was deleted (RBAC admin or SCIM provisioning).

  - `"group_list_viewed"`

    Admin viewed the list of RBAC groups.

  - `"group_member_added"`

    One or more members were added to a group.

  - `"group_member_addition_failed"`

    A request to add members to a group failed. Some of the requested members may have been added before the failure.

  - `"group_member_list_viewed"`

    Admin viewed the members of an RBAC group.

  - `"group_member_removal_failed"`

    A request to remove members from a group failed. Some of the requested members may have been removed before the failure.

  - `"group_member_removed"`

    One or more members were removed from a group.

  - `"group_project_shares_revoked"`

    An RBAC group's project shares in one organization were revoked in bulk.

  - `"group_skill_shares_revoked"`

    An RBAC group's skill shares in one organization were revoked in bulk.

  - `"group_updated"`

    A group was updated (RBAC admin or SCIM provisioning).

  - `"group_viewed"`

    A group was viewed.

  - `"group_visibility_updated"`

    An RBAC group's visibility policy was updated.

  - `"inference_hooks_circuit_breaker_tripped"`

    The organization's Inference hooks circuit breaker tripped automatically: calls to the organization's Inference hooks endpoint crossed a failure threshold, and inspection was suspended to protect live traffic. While tripped, requests are handled according to the organization's failure handling setting — allowed through uninspected (fail open) or rejected (fail closed) — and no per-request Inference hooks activities are recorded. Inspection turns back on by itself once the organization's Inference hooks endpoint returns a valid allow or deny answer to Anthropic's test request again, at least 3 minutes after the trip. An administrator can also end the tripped state by re-enabling Inference hooks inspection. If an administrator saves the Inference hooks settings after the trip (even without changing anything) or generates a new signing secret, inspection no longer turns back on by itself and stays off until an administrator re-enables it.

  - `"inference_hooks_config_deleted"`

    Inference hooks configuration was removed for the organization.

  - `"inference_hooks_config_updated"`

    Inference hooks configuration was created or updated for the organization.

  - `"inference_hooks_request_denied"`

    Inference hooks inspection denied a request. The request was blocked.

  - `"inference_hooks_request_failed_open"`

    A request proceeded without Inference hooks inspection because a verdict could not be obtained and the organization's Inference hooks configuration is set to fail open.

  - `"inference_hooks_signing_secret_generated"`

    A request signing secret was generated for the organization's Inference hooks configuration.

  - `"integration_user_connected"`

    User connected to an integration.

  - `"integration_user_disconnected"`

    User disconnected from an integration.

  - `"invoice_collection_method_updated"`

    Invoice collection method was changed.

  - `"lti_launch_initiated"`

    LTI launch was initiated.

  - `"lti_launch_success"`

    LTI launch completed successfully.

  - `"lti_platform_created"`

    Anthropic staff created an LTI platform integration on behalf of an org.

  - `"lti_platform_updated"`

    Anthropic staff updated an LTI platform integration on behalf of an org.

  - `"magic_link_login_failed"`

    A magic link sign-in attempt failed.

  - `"magic_link_login_initiated"`

    A user requested a magic link sign-in email.

  - `"magic_link_login_succeeded"`

    A user successfully signed in with a magic link email.

  - `"managed_organization_setup_completed"`

    Managed (AWS Marketplace) organization setup was completed.

  - `"marketplace_created"`

    Admin created an organization marketplace.

  - `"marketplace_deleted"`

    Admin deleted an organization marketplace.

  - `"marketplace_manager_role_assigned"`

    Admin allowed an RBAC custom role to manage an organization plugin marketplace.

  - `"marketplace_manager_role_unassigned"`

    Admin stopped an RBAC custom role from managing an organization plugin marketplace.

  - `"marketplace_updated"`

    Admin updated an organization marketplace.

  - `"marketplace_webhook_deleted"`

    Admin removed the GitHub push webhook for a marketplace.

  - `"marketplace_webhook_provisioned"`

    Admin provisioned a GitHub push webhook for a marketplace.

  - `"mcp_directory_server_created"`

    The organization created a draft MCP directory listing.

  - `"mcp_directory_server_deleted"`

    The organization deleted its MCP directory listing.

  - `"mcp_directory_server_published"`

    The organization published its approved MCP directory listing.

  - `"mcp_directory_server_updated"`

    The organization changed its MCP directory listing.

  - `"mcp_server_created"`

    An MCP server was added to the organization.

  - `"mcp_server_deleted"`

    An MCP server was removed from the organization.

  - `"mcp_server_managed_auth_issuer_registered"`

    An administrator asked an MCP server's authorization server to trust an identity issuer for the organization's enterprise managed authorization (auto-connect); the event is recorded whether the server accepted the request, refused it or gave no clear answer. Most attempts that ended before Claude tried to send the request, for example because the administrator declined at the authorization server's sign-in page, are not recorded, and rarely an attempt that got further may also go unrecorded.

  - `"mcp_server_managed_auth_token_exchanged"`

    A user attempted to obtain an access token for an MCP server via enterprise managed authorization (auto-connect). This event reports the outcomes of attempted token exchanges. Repeated failures with the same cause may be reported once until the cause changes, and requests refused before a token exchange is attempted are not reported, except the "connector_scope_not_granted" and "identity_assertion_refused" failures described under error_type.

  - `"mcp_server_managed_auth_updated"`

    An MCP server's enterprise managed authorization (auto-connect) settings were set, changed, or cleared, including when they were supplied while the server was being added or edited. Fields without a "previous_" prefix describe the settings after the change and are null when the server has no managed authorization settings afterwards; "previous_" fields describe the settings before the change and are null when the server had none before (always the case for a newly added server).

  - `"mcp_server_updated"`

    An MCP server's configuration was updated.

  - `"mcp_tool_policy_updated"`

    The permission restriction for an MCP tool was set or cleared.

  - `"meeting_assistant_access_failed"`

    A request to start or stop the Claude Meetings assistant was refused.

  - `"meeting_assistant_started"`

    The Claude Meetings assistant was started for a meeting on a member's behalf, to join as a separate participant and write its notes to a Claude project.

  - `"meeting_assistant_stopped"`

    The Claude Meetings assistant was stopped by a member or by the service.

  - `"meeting_assistant_updated"`

    The Claude Meetings assistant joined a meeting, did not join it or left it, was asked to pause or resume, or was told whether to treat an external guest as a colleague in the meeting.

  - `"meeting_notes_distributed"`

    The Claude Meetings assistant's notes of a meeting were distributed after the meeting, or could not be.

  - `"meeting_trusted_guest_added"`

    A member added an external guest to their list of trusted guests for meetings.

  - `"meeting_trusted_guest_removed"`

    A member removed an external guest from their list of trusted guests for meetings.

  - `"org_analytics_api_capability_updated"`

    Organization analytics_api capability was enabled or disabled.

  - `"org_ban_appeal_submitted"`

    A member asked Anthropic to review a ban on the organization.

  - `"org_bulk_delete_initiated"`

    Organization bulk deletion was initiated.

  - `"org_capability_grant_added"`

    A capability grant was added to a workspace, a role, or a cloud account linked in the Verification Portal.

  - `"org_capability_grant_removed"`

    A capability grant was removed from a workspace, a role, or a cloud account linked in the Verification Portal.

  - `"org_chat_cowork_unified_disabled"`

    The organization's setting for the unified Chat and Cowork experience was turned off.

  - `"org_chat_cowork_unified_enabled"`

    The organization's setting for the unified Chat and Cowork experience was turned on.

  - `"org_claude_code_data_sharing_disabled"`

    Organization Claude Code data sharing was disabled.

  - `"org_claude_code_data_sharing_enabled"`

    Organization Claude Code data sharing was enabled.

  - `"org_claude_code_desktop_disabled"`

    Organization Claude Code Desktop was disabled.

  - `"org_claude_code_desktop_enabled"`

    Organization Claude Code Desktop was enabled.

  - `"org_claude_code_managed_settings_assignment_deactivated"`

    A group with an assigned Claude Code managed-settings profile was deleted, so the profile no longer applies through that group.

  - `"org_claude_code_managed_settings_assignments_updated"`

    The organization's Claude Code group-based managed-settings assignment list was replaced: the ranked mapping of user groups to settings profiles, and the optional catch-all profile for users in no listed group.

  - `"org_claude_code_managed_settings_mode_updated"`

    The organization's Claude Code managed-settings serving mode was switched between the single organization-wide settings document and group-based profiles.

  - `"org_claude_code_managed_settings_profile_created"`

    A Claude Code managed-settings profile was created for the organization. Profile contents are referenced by identifier and version; the settings document itself is not part of the activity record.

  - `"org_claude_code_managed_settings_profile_deleted"`

    A Claude Code managed-settings profile was deleted.

  - `"org_claude_code_managed_settings_profile_updated"`

    A Claude Code managed-settings profile was updated (renamed, or its settings document replaced). Profile contents are referenced by identifier and version; the settings document itself is not part of the activity record.

  - `"org_claude_code_zero_data_retention_disabled"`

    A primary owner disabled zero data retention for Claude Code, so Claude Code content is retained according to the organization's data retention settings.

  - `"org_compliance_api_settings_updated"`

    Organization compliance API settings were updated.

  - `"org_connector_domain_guard_updated"`

    Enterprise admin changed whether connectors are restricted to verified domains.

  - `"org_cowork_act_without_asking_mode_disabled"`

    The "Act without asking" mode in Cowork was disabled for the organization, so members can no longer let Claude act without asking for approval.

  - `"org_cowork_act_without_asking_mode_enabled"`

    The "Act without asking" mode in Cowork was enabled for the organization, allowing members to let Claude act without asking for approval.

  - `"org_cowork_agent_disabled"`

    Organization Cowork Agent was disabled.

  - `"org_cowork_agent_enabled"`

    Organization Cowork Agent was enabled.

  - `"org_cowork_auto_mode_disabled"`

    The "Auto" permission mode in Cowork was disabled for the organization, so members can no longer let Claude approve its own actions after a safety check.

  - `"org_cowork_auto_mode_enabled"`

    The "Auto" permission mode in Cowork was enabled for the organization, allowing members to let Claude approve its own actions after a safety check.

  - `"org_cowork_browser_pane_disabled"`

    The in-app browser in Cowork was disabled for the organization, so Claude can no longer open or use websites in a browser pane during members' Cowork sessions.

  - `"org_cowork_browser_pane_enabled"`

    The in-app browser in Cowork was enabled for the organization, letting Claude open and use websites in a browser pane during members' Cowork sessions.

  - `"org_cowork_disabled"`

    Organization cowork was disabled.

  - `"org_cowork_enabled"`

    Organization cowork was enabled.

  - `"org_cowork_mcp_always_allow_disabled"`

    The "Always allow" option for connector tools in Cowork was disabled for the organization, so each use of a connector tool that can make changes requires approval. Read-only connector tools are not affected by this setting.

  - `"org_cowork_mcp_always_allow_enabled"`

    The "Always allow" option for connector tools in Cowork was enabled for the organization, letting members approve a connector tool that can make changes once and allow its later uses automatically. Read-only connector tools are not affected by this setting.

  - `"org_cowork_otlp_settings_updated"`

    The organization's Cowork OpenTelemetry monitoring export settings were updated.

  - `"org_cowork_remote_disabled"`

    Running Cowork in the cloud was disabled for the organization, so members can no longer run Cowork sessions in Anthropic-hosted remote environments.

  - `"org_cowork_remote_enabled"`

    Running Cowork in the cloud was enabled for the organization, allowing members to run Cowork sessions in Anthropic-hosted remote environments.

  - `"org_creation_blocked"`

    Organization creation was blocked.

  - `"org_data_export_accessed"`

    Organization data export file was accessed/downloaded via signed URL.

  - `"org_data_export_completed"`

    Organization data export was completed.

  - `"org_data_export_started"`

    Organization data export was started.

  - `"org_data_residency_updated"`

    The organization's inference data residency settings were updated.

  - `"org_deleted_via_bulk"`

    Organization was deleted via bulk operation.

  - `"org_deletion_requested"`

    Organization deletion was requested.

  - `"org_directory_resync_completed"`

    Organization directory resync completed successfully.

  - `"org_directory_resync_failed"`

    Organization directory resync failed.

  - `"org_directory_resync_started"`

    Organization directory resync was started asynchronously.

  - `"org_directory_sync_activated"`

    Organization directory sync was activated.

  - `"org_directory_sync_add_initiated"`

    Organization directory sync setup was initiated.

  - `"org_directory_sync_deleted"`

    Organization directory sync was deleted.

  - `"org_discoverability_disabled"`

    Admin disabled organization discoverability.

  - `"org_discoverability_enabled"`

    Admin enabled organization discoverability.

  - `"org_discoverability_settings_updated"`

    Admin updated organization discoverability settings.

  - `"org_domain_add_initiated"`

    Organization domain verification was initiated.

  - `"org_domain_removed"`

    Organization domain was removed.

  - `"org_domain_sso_enforcement_updated"`

    A verified domain's single sign-on requirement changed, per surface.

  - `"org_domain_sso_routing_updated"`

    A verified domain's single sign-on routing was saved or changed. Lists the identity provider connections the domain's users sign in through before and after; the two lists are the same when a save changed nothing.

  - `"org_domain_verified"`

    Organization domain was verified.

  - `"org_entra_tenant_linked"`

    A Microsoft Entra tenant was linked to the organization.

  - `"org_entra_tenant_unlinked"`

    A Microsoft Entra tenant was unlinked from the organization.

  - `"org_external_key_created"`

    A CMEK external key config was created.

  - `"org_external_key_deleted"`

    A CMEK external key config was deleted.

  - `"org_external_key_updated"`

    A CMEK external key config was updated.

  - `"org_external_key_validated"`

    A CMEK external key config was validated against the customer's KMS.

  - `"org_external_storage_activated"`

    An organization activated its External Storage after the storage passed verification.

  - `"org_external_storage_created"`

    An organization registered a storage bucket it owns as External Storage.

  - `"org_external_storage_deleted"`

    An organization deleted its External Storage.

  - `"org_external_storage_draining"`

    External Storage began draining: the workspace update or archive that detached it left no workspace using it. Once that detach takes effect, no new data goes to the storage's bucket; the data already in the bucket is kept until it expires.

  - `"org_external_storage_updated"`

    An organization updated its External Storage.

  - `"org_hipaa_artifacts_terms_accepted"`

    An owner of the organization accepted the terms for using artifacts with the HIPAA configuration enabled.

  - `"org_hipaa_claude_code_cowork_restrictions_deferred"`

    The HIPAA configuration for Claude Code (local mode) and Cowork (local mode) was left off for the organization when the configuration launched, and stays off until it is applied.

  - `"org_hipaa_claude_code_cowork_restrictions_enabled"`

    The HIPAA configuration was applied to Claude Code (local mode) and Cowork (local mode) for the organization.

  - `"org_hipaa_full_configuration_enabled"`

    The unified HIPAA configuration, which extends the HIPAA configuration to unified Claude, Claude Code cloud sessions and other cloud features, was enabled for the organization.

  - `"org_hipaa_self_serve_enabled"`

    A primary owner accepted the Business Associate Agreement and enabled the HIPAA configuration for the organization through the self-serve flow.

  - `"org_idp_connection_created"`

    An identity provider connection was added to the parent organization.

  - `"org_idp_connection_deleted"`

    An identity provider connection was removed from the parent organization, along with the settings that referenced it.

  - `"org_idp_connection_updated"`

    An identity provider connection's settings were changed.

  - `"org_invite_link_disabled"`

    Organization invite link was disabled.

  - `"org_invite_link_generated"`

    Organization invite link was generated.

  - `"org_invite_link_regenerated"`

    Organization invite link was regenerated (previous link invalidated).

  - `"org_invite_viewed"`

    An organization invite was viewed.

  - `"org_invites_listed"`

    Organization invites were listed.

  - `"org_ip_restriction_created"`

    Organization IP restriction was created.

  - `"org_ip_restriction_deleted"`

    Organization IP restriction was deleted.

  - `"org_ip_restriction_updated"`

    Organization IP restriction was updated.

  - `"org_join_proposal_decided"`

    Approve or reject decision on a parent-org join proposal.

  - `"org_join_request_approved"`

    Admin approved a join request.

  - `"org_join_request_created"`

    User requested to join an organization.

  - `"org_join_request_dismissed"`

    Admin dismissed a join request.

  - `"org_join_request_instant_approved"`

    Join request was instantly approved.

  - `"org_join_requests_bulk_dismissed"`

    Admin bulk-dismissed join requests.

  - `"org_library_submission_created"`

    A member submitted one of their own skills or plugins for publication into the organization library.

  - `"org_library_submission_resolved"`

    A member's submission of a skill or plugin to the organization library was accepted or denied, or an accepted one finished publishing.

  - `"org_library_submission_withdrawn"`

    A pending submission to the organization library was withdrawn before any reviewer decided on it.

  - `"org_magic_link_second_factor_toggled"`

    Organization magic link second factor was toggled.

  - `"org_member_avatar_removed"`

    An administrator removed another member's profile picture.

  - `"org_member_invites_disabled"`

    Admin disabled member invites for the organization.

  - `"org_member_invites_enabled"`

    Admin enabled member invites for the organization.

  - `"org_members_exported"`

    Organization members list was exported as CSV.

  - `"org_model_default_updated"`

    An organization or role default model setting was changed by an administrator.

  - `"org_model_low_agentic_mode_updated"`

    An administrator turned efficient mode for unified Chat and Cowork on or off for an organization or a role.

  - `"org_model_router_updated"`

    An administrator turned the model router for unified Chat and Cowork on or off for an organization or a role.

  - `"org_office_agents_otlp_settings_updated"`

    The organization's Office agents OpenTelemetry monitoring export settings were updated.

  - `"org_parent_join_proposal_created"`

    Organization parent join proposal was created.

  - `"org_parent_search_performed"`

    Organization parent search was performed.

  - `"org_product_data_deletion_requested"`

    Deletion of a product's data for all members of the organization was requested.

  - `"org_purview_sensitivity_label_updated"`

    A Microsoft Purview sensitivity label was added to or removed from the organization's list of blocked labels.

  - `"org_security_control_attestation_updated"`

    The organization's attestation for a security control was recorded, changed, renewed or cleared by an administrator, or was ended automatically.

  - `"org_sso_add_initiated"`

    Organization SSO setup was initiated.

  - `"org_sso_connection_activated"`

    Organization SSO connection was activated.

  - `"org_sso_connection_deactivated"`

    Organization SSO connection was deactivated.

  - `"org_sso_connection_deleted"`

    Organization SSO connection was deleted.

  - `"org_sso_group_role_mappings_updated"`

    Organization SSO group role mappings were updated.

  - `"org_sso_provisioning_mode_changed"`

    Organization SSO provisioning mode was changed.

  - `"org_sso_scim_welcome_email_toggled"`

    Organization SCIM-provisioned welcome email was toggled.

  - `"org_sso_seat_tier_assignment_toggled"`

    Organization SSO seat tier assignment was toggled.

  - `"org_sso_seat_tier_mappings_updated"`

    Organization SSO seat tier mappings were updated.

  - `"org_sso_toggled"`

    Organization SSO was toggled on or off.

  - `"org_sync_deleting_synchronized_files_started"`

    Organization started deleting synchronized files.

  - `"org_sync_synchronized_files_deleted"`

    Organization synchronized files were deleted.

  - `"org_taint_added"`

    A compliance marker (taint) was added to an organization, for example the marker that records its HIPAA configuration.

  - `"org_taint_removed"`

    A compliance marker (taint) was removed from an organization.

  - `"org_user_deleted"`

    User was removed from organization.

  - `"org_user_invite_accepted"`

    Organization user invite was accepted.

  - `"org_user_invite_deleted"`

    Organization user invite was deleted.

  - `"org_user_invite_re_sent"`

    Organization user invite was re-sent.

  - `"org_user_invite_rejected"`

    Organization user invite was rejected.

  - `"org_user_invite_sent"`

    Organization user invite was sent.

  - `"org_user_left"`

    User removed themselves from organization.

  - `"org_user_shares_retained"`

    A member left or was removed from the organization while projects, skills, plugins, or chats they had shared were still shared, and those shares were kept.

  - `"org_user_trusted_devices_revoked"`

    An organization admin revoked a member's trusted devices and signed the member out of all active sessions.

  - `"org_user_viewed"`

    An organization user was viewed.

  - `"org_users_listed"`

    Organization users were listed.

  - `"org_warning_appeal_submitted"`

    A member sent Anthropic a request to review a usage policy warning.

  - `"org_work_across_apps_disabled"`

    The organization's "Let Claude work across apps" setting was turned off.

  - `"org_work_across_apps_enabled"`

    The organization's "Let Claude work across apps" setting was turned on.

  - `"org_workspace_policy_updated"`

    An organization updated its Workspace Policy. Each member is included only when the organization is enabled for it.

  - `"organization_address_updated"`

    The organization's billing or shipping address was updated.

  - `"organization_icon_deleted"`

    Organization's custom icon deleted.

  - `"organization_icon_updated"`

    Organization's custom icon uploaded or replaced.

  - `"owned_projects_access_restored"`

    Access to owned projects was restored.

  - `"parent_organization_centralized_management_enrolled"`

    A parent organization was enrolled in centralized management.

  - `"parent_organization_centralized_management_organization_updated"`

    An organization's approval of its parent organization's Centralized Management setup changed, or its administrators were reminded to approve.

  - `"parent_organization_centralized_management_setup_updated"`

    The Centralized Management setup of a parent organization changed: it was started or abandoned, its proposed administrators changed, its remaining organizations were force approved, or it completed.

  - `"parent_organization_centralized_management_unenrolled"`

    A parent organization was unenrolled from centralized management.

  - `"parent_organization_child_attached"`

    An organization was attached to a parent organization.

  - `"parent_organization_child_detached"`

    An organization was detached from its parent organization.

  - `"parent_organization_member_removed"`

    A parent-organization admin role was removed from a user.

  - `"parent_organization_member_updated"`

    A parent-organization admin role was granted or changed for a user.

  - `"parent_organization_settings_updated"`

    Parent organization settings were updated.

  - `"payment_method_removed"`

    A saved payment method was removed from the organization.

  - `"payment_method_updated"`

    The organization's default payment method was updated.

  - `"pending_share_created"`

    A pending share of a project or skill was created for an email address that is not yet an organization member.

  - `"pending_share_revoked"`

    A pending share of a project or skill was revoked before the invitee joined the organization.

  - `"phone_code_sent"`

    User requested a phone verification code.

  - `"phone_code_verified"`

    User successfully verified their phone code.

  - `"platform_agent_archived"`

    An agent was archived on the API platform.

  - `"platform_agent_created"`

    An agent was created on the API platform.

  - `"platform_agent_deleted"`

    An agent was deleted from the API platform.

  - `"platform_agent_deployment_archived"`

    An agent deployment was archived on the API platform.

  - `"platform_agent_deployment_created"`

    An agent deployment was created on the API platform.

  - `"platform_agent_deployment_deleted"`

    An agent deployment was deleted from the API platform.

  - `"platform_agent_deployment_paused"`

    An agent deployment was paused on the API platform.

  - `"platform_agent_deployment_run_triggered"`

    An agent deployment was run on demand on the API platform.

  - `"platform_agent_deployment_unpaused"`

    An agent deployment was resumed on the API platform.

  - `"platform_agent_deployment_updated"`

    An agent deployment was updated on the API platform.

  - `"platform_agent_session_archived"`

    An agent session was archived on the API platform.

  - `"platform_agent_session_created"`

    An agent session was created on the API platform.

  - `"platform_agent_session_deleted"`

    An agent session was deleted from the API platform.

  - `"platform_agent_session_resource_added"`

    A resource was attached to an agent session.

  - `"platform_agent_session_resource_deleted"`

    A resource attached to an agent session was removed.

  - `"platform_agent_session_resource_updated"`

    A resource attached to an agent session was updated.

  - `"platform_agent_session_thread_archived"`

    A thread within an agent session was archived.

  - `"platform_agent_session_updated"`

    An agent session was updated on the API platform.

  - `"platform_agent_updated"`

    An agent was updated on the API platform.

  - `"platform_api_key_created"`

    An API key was created.

  - `"platform_api_key_updated"`

    An API key was updated.

  - `"platform_app_attest_authentication"`

    An attested mobile device attempted to exchange an Apple App Attest assertion for Anthropic API credentials.

  - `"platform_billing_upgraded_to_prepaid"`

    The organization's API billing was upgraded to the prepaid plan.

  - `"platform_clearance_workspace_grant_request_cleared"`

    A workspace's clearance grant request was removed.

  - `"platform_clearance_workspace_grant_request_set"`

    A workspace's clearance grant request was created or updated.

  - `"platform_clearance_workspace_program_request_cleared"`

    A workspace's clearance program assignment was removed.

  - `"platform_clearance_workspace_program_request_set"`

    A workspace's clearance program assignment was created or updated.

  - `"platform_cost_report_viewed"`

    The cost report was viewed.

  - `"platform_dream_archived"`

    A Dream (asynchronous memory-consolidation job) was archived.

  - `"platform_dream_cancelled"`

    A Dream (asynchronous memory-consolidation job) was cancelled before it completed.

  - `"platform_dream_created"`

    A Dream (asynchronous memory-consolidation job) was created.

  - `"platform_federated_authentication"`

    A federated workload identity attempted to exchange an OIDC token for Anthropic API credentials, or an OAuth app attempted to authenticate with a token from its identity provider.

  - `"platform_federation_issuer_archived"`

    An OIDC federation issuer was archived.

  - `"platform_federation_issuer_created"`

    An OIDC federation issuer was created, registering an external identity provider that federation rules can trust for workload authentication.

  - `"platform_federation_issuer_updated"`

    An OIDC federation issuer was updated.

  - `"platform_federation_rule_archived"`

    An OIDC federation rule was archived.

  - `"platform_federation_rule_created"`

    An OIDC federation rule was created, allowing tokens from a federation issuer to authenticate as a service account, a user or an OAuth app. Rules may additionally match on token claims or a condition expression, which are not included in this event.

  - `"platform_federation_rule_updated"`

    An OIDC federation rule was updated.

  - `"platform_federation_rule_workspace_added"`

    A federation rule was enabled for a workspace.

  - `"platform_federation_rule_workspace_removed"`

    A federation rule was disabled for a workspace.

  - `"platform_file_content_downloaded"`

    Activity logged when file content is downloaded via GET /v1/files/{file_id}/content.

  - `"platform_file_deleted"`

    Activity logged when a file is deleted via DELETE /v1/files/{file_id}.

  - `"platform_file_uploaded"`

    Activity logged when a file is uploaded via POST /v1/files.

  - `"platform_google_managed_project_data_controls_updated"`

    The Google-managed data controls of a Google Cloud project were updated.

  - `"platform_memory_created"`

    An agent memory document was created.

  - `"platform_memory_deleted"`

    An agent memory document was deleted.

  - `"platform_memory_store_archived"`

    An agent memory store was archived. Archived stores reject new memory writes and cannot be attached to new sessions; deletion and redaction remain permitted for privacy scrubbing.

  - `"platform_memory_store_created"`

    An agent memory store was created.

  - `"platform_memory_store_deleted"`

    An agent memory store was deleted. Memory content removal may complete asynchronously for very large stores.

  - `"platform_memory_store_updated"`

    An agent memory store's name, description, or metadata was updated.

  - `"platform_memory_updated"`

    An agent memory document's content or path was updated.

  - `"platform_memory_version_redacted"`

    A historical version of an agent memory document was redacted. Redaction scrubs the stored content of a specific version while preserving the version's existence in the history.

  - `"platform_message_batch_deleted"`

    A Message Batch, with its results, was deleted via DELETE /v1/messages/batches/{message_batch_id}.

  - `"platform_oauth_app_client_secret_created"`

    A client secret was created for an OAuth app, so the app can authenticate with it.

  - `"platform_oauth_app_client_secret_revoked"`

    A client secret of an OAuth app was revoked, so the app can no longer authenticate with it.

  - `"platform_oauth_app_created"`

    An OAuth app was created.

  - `"platform_oauth_app_revoked"`

    An OAuth app was revoked.

  - `"platform_oauth_app_updated"`

    An OAuth app was updated.

  - `"platform_oauth_connection_granted"`

    A member of the organization approved an OAuth app's request to connect, creating a new OAuth connection.

  - `"platform_oauth_connection_revoked"`

    An OAuth connection, the consent given to an OAuth app, was revoked, so the app can no longer get new tokens through it. Not every revocation is recorded. One by the app, or by the organization that registered the app, is recorded, if at all, only in that organization.

  - `"platform_organization_created"`

    An owner of the organization created a Claude Console organization under the same parent organization.

  - `"platform_plugin_directory_submission_created"`

    A plugin directory submission was created on the API platform. A plugin directory submission is a request to list a plugin in the public plugin directory.

  - `"platform_plugin_directory_submission_deleted"`

    A plugin directory submission was deleted on the API platform.

  - `"platform_plugin_directory_submission_updated"`

    A plugin directory submission was updated on the API platform.

  - `"platform_prepaid_credits_purchased"`

    Prepaid credits were purchased for the organization.

  - `"platform_service_account_archived"`

    A service account was archived.

  - `"platform_service_account_created"`

    A service account was created.

  - `"platform_service_account_updated"`

    A service account was updated.

  - `"platform_service_account_workspace_member_added"`

    A service account was added as a member of a workspace.

  - `"platform_service_account_workspace_member_removed"`

    A service account was removed from a workspace.

  - `"platform_service_account_workspace_member_updated"`

    A service account's workspace membership role was updated.

  - `"platform_signing_key_created"`

    Activity logged when a new request-signing key is registered for the org.

  - `"platform_signing_key_deleted"`

    Activity logged when a signing key is permanently deleted.

  - `"platform_signing_key_rotated"`

    Activity logged when an in-memory signing key is rotated.

  - `"platform_skill_version_content_downloaded"`

    The content of a skill version was downloaded through the Skills API.

  - `"platform_skill_version_created"`

    Activity logged when a skill version is created via POST /v1/skills/{skill_id}/versions.

  - `"platform_skill_version_deleted"`

    Activity logged when a skill version is deleted via DELETE /v1/skills/{skill_id}/versions/{version}.

  - `"platform_spend_limit_alert_emails_updated"`

    Spend limit alert email addresses and role targets were updated for an org.

  - `"platform_spend_limit_created"`

    An org-level fixed-dollar spend limit was created.

  - `"platform_spend_limit_deleted"`

    An org-level spend limit was removed.

  - `"platform_spend_limit_updated"`

    The amount of an org-level spend limit was changed, or the limit was snoozed or its snooze was removed.

  - `"platform_telemetry_destination_auto_disabled"`

    A telemetry destination was disabled automatically after deliveries to it failed, so no telemetry is sent to it until an administrator enables it again.

  - `"platform_telemetry_destination_created"`

    A telemetry destination was registered for the organization.

  - `"platform_telemetry_destination_deleted"`

    A telemetry destination was deleted.

  - `"platform_telemetry_destination_updated"`

    A telemetry destination's configuration was updated. State changes and changes of its workspace scope (the type, or the list through an update's workspace_ids) are included; the workspaces an update took off or put on the list are also recorded as workspace_removed and workspace_added activities. Previous and current values are recorded only for the endpoint URL, the traces URL, the content mode and the workspaces type.

  - `"platform_telemetry_destination_workspace_added"`

    A workspace was added to the workspace list of a telemetry destination. When the list type is "include", the destination starts to receive the spans of that workspace; when it is "exclude", the destination stops receiving them.

  - `"platform_telemetry_destination_workspace_removed"`

    A workspace was removed from the workspace list of a telemetry destination, by a change to the list or because the destination was deleted. When the list type is "include", the destination stops receiving the spans of that workspace; when it is "exclude", the destination receives them again unless the destination was deleted.

  - `"platform_usage_report_claude_code_viewed"`

    The Claude Code usage report was viewed.

  - `"platform_usage_report_messages_viewed"`

    The messages usage report was viewed.

  - `"platform_user_profile_deleted"`

    A user profile was deleted.

  - `"platform_user_profile_google_managed_data_controls_updated"`

    The Google-managed data controls of a user profile were updated.

  - `"platform_vault_archived"`

    A vault was archived on the API platform. Credentials stored in the vault were archived with it.

  - `"platform_vault_created"`

    A vault was created on the API platform. Vaults are workspace-scoped containers that store credentials that agents use to access external tools.

  - `"platform_vault_credential_archived"`

    A vault credential was archived on the API platform.

  - `"platform_vault_credential_created"`

    A credential was added to a vault on the API platform.

  - `"platform_vault_credential_deleted"`

    A vault credential was permanently deleted on the API platform.

  - `"platform_vault_credential_updated"`

    A vault credential's settings were updated on the API platform.

  - `"platform_vault_deleted"`

    A vault was permanently deleted on the API platform. Credentials stored in the vault were deleted with it.

  - `"platform_vault_updated"`

    A vault's settings were updated on the API platform.

  - `"platform_webhook_endpoint_created"`

    A webhook endpoint was created.

  - `"platform_webhook_endpoint_deleted"`

    A webhook endpoint was deleted.

  - `"platform_webhook_endpoint_secret_updated"`

    A webhook endpoint's signing secret was rotated. The previous secret was invalidated immediately.

  - `"platform_webhook_endpoint_updated"`

    A webhook endpoint's configuration was updated.

  - `"platform_workspace_anthropic_human_review_updated"`

    The Anthropic human review setting of a workspace was enabled or disabled.

  - `"platform_workspace_archived"`

    A workspace was archived.

  - `"platform_workspace_created"`

    A workspace was created.

  - `"platform_workspace_external_storage_attached"`

    External Storage was attached to a workspace. Once the attach takes effect, the prompts and completions Anthropic retains from the workspace go to the storage's bucket.

  - `"platform_workspace_external_storage_detached"`

    External Storage was detached from a workspace, by an update that cleared or changed the workspace's storage, or by archiving the workspace.

  - `"platform_workspace_inference_data_retention_disabled"`

    The zero data retention override was disabled for a workspace.

  - `"platform_workspace_inference_data_retention_enabled"`

    The zero data retention override was enabled for a workspace.

  - `"platform_workspace_member_added"`

    A member was added to a workspace.

  - `"platform_workspace_member_removed"`

    A member was removed from a workspace.

  - `"platform_workspace_member_updated"`

    A workspace member was updated.

  - `"platform_workspace_member_viewed"`

    A workspace member was viewed.

  - `"platform_workspace_members_listed"`

    Workspace members were listed.

  - `"platform_workspace_rate_limit_deleted"`

    A workspace rate limit was deleted.

  - `"platform_workspace_rate_limit_updated"`

    A workspace rate limit was created or updated.

  - `"platform_workspace_updated"`

    A workspace was updated.

  - `"platform_workspace_user_profile_attached"`

    A user profile was attached to a workspace, so that inference requests served by the workspace must name that profile.

  - `"plugin_installation_preference_updated"`

    An org admin changed the installation preference for a plugin.

  - `"prepaid_auto_recharge_disabled"`

    Auto-recharge was disabled for API prepaid org.

  - `"prepaid_auto_recharge_updated"`

    Auto-recharge settings were updated for API prepaid org.

  - `"prepaid_extra_usage_auto_reload_disabled"`

    Prepaid usage credit auto-reload was disabled.

  - `"prepaid_extra_usage_auto_reload_enabled"`

    Prepaid usage credit auto-reload was enabled.

  - `"prepaid_extra_usage_auto_reload_settings_updated"`

    Prepaid usage credit auto-reload settings were updated.

  - `"primary_owner_transferred"`

    Primary owner role was transferred to another org member.

  - `"rbac_role_assigned"`

    Admin assigned an RBAC custom role to a principal.

  - `"rbac_role_created"`

    Admin created an RBAC custom role.

  - `"rbac_role_deleted"`

    Admin deleted an RBAC custom role.

  - `"rbac_role_grant_updated"`

    Admin requested a capability grant for an RBAC custom role, or removed it.

    Records the admin's change to the role. Whether the grant is currently in
    effect on the role is reported separately.

  - `"rbac_role_permission_added"`

    A permission was added to an RBAC custom role.

    A request records one activity per permission it asks to add, including any
    the role already had, so a retry still leaves a complete audit record.

  - `"rbac_role_permission_removed"`

    A permission was removed from an RBAC custom role.

    A request records one activity per permission it asks to remove, including
    any the role already lacked, so a retry still leaves a complete audit
    record.

  - `"rbac_role_unassigned"`

    Admin unassigned an RBAC custom role from a principal.

  - `"rbac_role_updated"`

    Admin updated an RBAC custom role.

  - `"role_assignment_granted"`

    Role assignment was granted.

  - `"role_assignment_revoked"`

    Role assignment was revoked.

  - `"scim_user_created"`

    A SCIM user was provisioned.

  - `"scim_user_deleted"`

    A SCIM user was deleted.

  - `"scim_user_updated"`

    A SCIM user was updated.

  - `"scoped_api_key_deleted"`

    A scoped API key was deleted.

  - `"scoped_api_key_updated"`

    A scoped API key was renamed or its activation state changed.

  - `"seat_tier_changes_cancelled"`

    Scheduled seat tier downgrades were cancelled.

  - `"seat_tiers_purchased"`

    Seat tiers were purchased or upgraded on a subscription.

  - `"service_created"`

    Activity logged when an org service is explicitly created.

  - `"service_deleted"`

    Activity logged when an org service is deleted.

  - `"service_key_created"`

    Activity logged when a new org service key is created.

  - `"service_key_revoked"`

    Activity logged when an org service key is revoked.

  - `"session_revoked"`

    User revoked a specific session.

  - `"session_share_accessed"`

    Session share was accessed.

  - `"session_share_created"`

    Session share was created.

  - `"session_share_revoked"`

    Session share was revoked.

  - `"slack_workspace_claim_revoked"`

    A Slack workspace or Enterprise Grid organization was disconnected from the organization for Claude in Slack.

  - `"slack_workspace_claimed"`

    A Slack workspace or Enterprise Grid organization was connected to the organization for Claude in Slack.

  - `"social_login_succeeded"`

    A user successfully signed in with a social identity provider (Google, Apple, or Microsoft).

  - `"sso_login_failed"`

    An SSO sign-in attempt failed.

  - `"sso_login_initiated"`

    A user started an SSO sign-in flow.

  - `"sso_login_succeeded"`

    A user successfully signed in with SSO.

  - `"sso_second_factor_magic_link"`

    SSO second factor magic link was used.

  - `"step_up_authentication_failed"`

    An additional identity check failed.

  - `"step_up_authentication_succeeded"`

    The user completed an additional identity check to confirm a sensitive action.

  - `"step_up_credential_enrolled"`

    A user enrolled a passkey for confirming sensitive actions on their account.

  - `"step_up_credential_revoked"`

    A passkey for confirming sensitive actions was removed from a user's account.

  - `"subscription_cancellation_scheduled"`

    Subscription cancellation was scheduled at end of billing period.

  - `"subscription_quantity_updated"`

    Contracted subscription seat quantity was updated.

  - `"subscription_renewed"`

    A subscription was renewed.

  - `"subscription_resumed"`

    A scheduled subscription cancellation was reversed.

  - `"subscription_started"`

    A new subscription was created (Team or Enterprise).

  - `"subscription_upgraded"`

    Subscription plan was upgraded (e.g. Team to Enterprise).

  - `"trusted_device_credential_rotated"`

    The identity-verification credential of a trusted device was rotated to a new key.

  - `"trusted_device_enrolled"`

    A device was enrolled as a trusted device for the user's account. Trusted devices can be used to confirm the user's identity for sensitive actions.

  - `"trusted_device_revoked"`

    A trusted device was removed from the user's account.

  - `"tunnel_archived"`

    An MCP tunnel was archived.

  - `"tunnel_certificate_added"`

    An inner-TLS CA certificate was added to a tunnel.

  - `"tunnel_certificate_revoked"`

    An inner-TLS CA certificate was revoked from a tunnel.

  - `"tunnel_created"`

    An MCP tunnel was created.

  - `"tunnel_token_minted"`

    An access token for MCP tunnels was created.

  - `"tunnel_token_revealed"`

    The Cloudflare connector secret for a tunnel was revealed to the caller.

  - `"tunnel_token_revoked"`

    An access token for MCP tunnels was revoked.

  - `"tunnel_token_rotated"`

    The Cloudflare connector secret for a tunnel was rotated.

    `tunnel_token_id` is the id of the *newly-issued* token. The previous
    token is invalidated by the rotation and its id is not recorded here.

  - `"two_step_verification_method_added"`

    A two-step verification method was added to a user's account.

  - `"two_step_verification_method_removed"`

    A two-step verification method was removed from a user's account.

  - `"user_consent_recorded"`

    User granted a consent for a specific entity (e.g. consumer health consent for an MCP server).

  - `"user_consent_revoked"`

    User revoked a previously granted consent for a specific entity.

  - `"user_logged_out"`

    A user signed out of one or all sessions.

  - `"verification_evidence_submitted"`

    Verification evidence was submitted for an organization's verification.

  - `"verification_portal_account_linked"`

    An account was linked to the organization in the Verification Portal.

  - `"verification_portal_account_unlinked"`

    An account that had been linked in the Verification Portal was unlinked from the organization.

  - `"verification_program_application_created"`

    An organization applied to a verification program.

  - `"verification_program_role_invite_sent"`

    A person was invited by email to hold a role in the organization's verification program.

  - `"workspace_member_spend_limit_created"`

    A per-member or workspace-default Claude Code spend limit was created.

  - `"workspace_member_spend_limit_deleted"`

    A per-member or workspace-default Claude Code spend limit was deleted.

  - `"workspace_member_spend_limit_updated"`

    A per-member Claude Code spend limit amount was updated.

  - `"workspace_spend_limit_alert_emails_updated"`

    Spend limit alert email recipients were updated for a workspace.

  - `"workspace_spend_limit_created"`

    A workspace-level API spend limit was created.

  - `"workspace_spend_limit_deleted"`

    A workspace-level API spend limit was deleted.

  - `"workspace_spend_limit_updated"`

    The amount of a workspace-level API spend limit was changed.

- `limit: optional number`

  Maximum results (default: 100, max: 5000)

  default: 100, minimum: 1, maximum: 5000

- `order: optional "asc" or "desc"`

  Sort direction by `created_at`. `desc` (default) returns newest-first; `asc` returns oldest-first for incremental sync. Activities become queryable after a short asynchronous ingestion delay. When using `asc` with `after_id` for incremental sync, late-arriving rows with timestamps behind the cursor will be skipped; consumers that need at-least-once delivery should periodically re-poll an overlap window via `created_at.gte` and deduplicate by `id`. `after_id` and `before_id` are relative to this order.

  default: desc

  - `"asc"`

  - `"desc"`

- `"organization_ids[]": optional array of string`

  Filter activities by organization IDs (accepts `org_...` or organization UUID, up to 20). Enumerate IDs via `GET /v1/compliance/organizations`.

- `"user_ids[]": optional array of string`

  Alias for `actor_ids[]`, for consistency with other compliance routes. If both are provided, the lists are merged.

### Headers

- `"anthropic-version": string`

  The version of the Claude API to use. Send an available version on every request. A request that sends any other value, including an empty one, returns a 400 error. This endpoint treats a request that omits this header as version `2023-06-01`; some other Compliance API endpoints return a 400 error instead.

  See [API versions](https://platform.claude.com/docs/en/api/versioning?sdk=http) for the available versions.

- `"x-api-key": optional string`

### Returns

- `data: optional array of AbuseDecisionReceived or AccountDeleted or AccountMigrationCompleted or 711 more`

  List of activity records. Each element's `type` field identifies which activity it is and which additional fields are present.

  - `AbuseDecisionReceived object`

    An external anti-abuse service reported a consequential decision about a sign-in or sign-up attempt.

    - `type: optional "abuse_decision_received"`

      default: abuse_decision_received

    - `actor: APIActor or UserActor or UnauthenticatedUserActor or 9 more`

      - `APIActor object`

        - `type: optional "api_actor"`

          default: api_actor

        - `api_key_id: string`

        - `ip_address: string`

        - `user_agent: string`

      - `UserActor object`

        - `type: optional "user_actor"`

          default: user_actor

        - `email_address: string`

          format: email

        - `ip_address: string`

        - `user_agent: string`

        - `user_id: string`

      - `UnauthenticatedUserActor object`

        - `type: optional "unauthenticated_user_actor"`

          default: unauthenticated_user_actor

        - `ip_address: string`

        - `user_agent: string`

        - `unauthenticated_email_address: optional string or null`

          format: email

      - `AnthropicActor object`

        - `type: optional "anthropic_actor"`

          default: anthropic_actor

        - `email_address: optional string or null`

          format: email

      - `SystemActor object`

        Automated background processing performed by Anthropic systems, acting
        without a user or customer credential.

        - `type: optional "system_actor"`

          default: system_actor

        - `service: optional string or null`

          Name of the automated process that performed the action, when known.

      - `AgentActor object`

        An agent acting under its own identity rather than a user's.

        - `type: optional "agent_actor"`

          default: agent_actor

        - `agent_id: string`

          The agent's ID, such as "cagt_01HX...".

      - `AdminAPIKeyActor object`

        - `type: optional "admin_api_key_actor"`

          default: admin_api_key_actor

        - `admin_api_key_id: string`

        - `ip_address: string`

        - `user_agent: string`

      - `ServiceAccountActor object`

        - `type: optional "service_account_actor"`

          default: service_account_actor

        - `ip_address: string`

        - `service_account_id: string`

        - `user_agent: string`

      - `ScimDirectorySyncActor object`

        - `type: optional "scim_directory_sync_actor"`

          default: scim_directory_sync_actor

        - `directory_id: string`

        - `workos_event_id: string`

        - `idp_connection_type: optional string or null`

      - `FederatedIdentityActor object`

        A federated external workload authenticated via a verified OIDC token.

        Carries the verified issuer, subject, and audience claims from the
        presented JWT.

        - `type: optional "federated_identity_actor"`

          default: federated_identity_actor

        - `issuer: string`

        - `subject: string`

        - `audience: optional array of string`

        - `ip_address: optional string or null`

        - `user_agent: optional string or null`

      - `FederatedActor object`

        An external identity asserted by a trusted provider — a cloud-provider
        gateway or a customer-registered federation issuer — acting without an
        Anthropic-provisioned account or service account.

        - `type: optional "federated_actor"`

          default: federated_actor

        - `provider: Aws or Azure or Gcp or Oidc`

          - `Aws object`

            Asserting party: the AWS account the organization is bound to.

            - `type: optional "aws"`

              default: aws

            - `account_id: string`

            - `signed_principal: string`

              The AWS-signed ARN of the IAM principal that requested the token.

          - `Azure object`

            Asserting party: the Azure subscription the organization is bound to.

            - `type: optional "azure"`

              default: azure

            - `subscription_id: string`

          - `Gcp object`

            Asserting party: the GCP project the organization is bound to.

            - `type: optional "gcp"`

              default: gcp

            - `project_number: string`

          - `Oidc object`

            Asserting party: a customer-registered OIDC federation issuer.

            - `type: optional "oidc"`

              default: oidc

            - `issuer: optional string or null`

              The federation issuer's URL. Null when the presented credential failed verification.

        - `ip_address: optional string or null`

        - `subject: optional string or null`

          The provider's verified identifier for the caller; its form depends on the provider.

        - `user_agent: optional string or null`

      - `AttestedDeviceActor object`

        An attested mobile device authenticated via Apple App Attest.

        - `type: optional "attested_device_actor"`

          default: attested_device_actor

        - `external_client_id: string`

        - `kid_hash: string`

        - `ip_address: optional string or null`

        - `user_agent: optional string or null`

    - `decision: "blocked" or "unspecified"`

      The decision applied to the session.

      - `"blocked"`

      - `"unspecified"`

    - `id: optional string`

      Unique identifier for the activity e.g. 'activity_abcd1234'

    - `abuse_session_id: optional string or null`

      The anti-abuse service's opaque session identifier for correlation.

    - `created_at: optional string`

      When this activity occurred.

      format: date-time

    - `organization_id: optional string or null`

      Organization ID this activity is associated with

    - `organization_uuid: optional string or null`

      Organization UUID where the activity occurred. Null when the activity is not tied to an organization (for example, login and logout events or calls to the Compliance API).

  - `AccountDeleted object`

    User-initiated self-service account deletion.

    - `type: optional "account_deleted"`

      default: account_deleted

    - `actor: APIActor or UserActor or UnauthenticatedUserActor or 9 more`

      - `APIActor object`

        - `type: optional "api_actor"`

          default: api_actor

        - `api_key_id: string`

        - `ip_address: string`

        - `user_agent: string`

      - `UserActor object`

        - `type: optional "user_actor"`

          default: user_actor

        - `email_address: string`

          format: email

        - `ip_address: string`

        - `user_agent: string`

        - `user_id: string`

      - `UnauthenticatedUserActor object`

        - `type: optional "unauthenticated_user_actor"`

          default: unauthenticated_user_actor

        - `ip_address: string`

        - `user_agent: string`

        - `unauthenticated_email_address: optional string or null`

          format: email

      - `AnthropicActor object`

        - `type: optional "anthropic_actor"`

          default: anthropic_actor

        - `email_address: optional string or null`

          format: email

      - `SystemActor object`

        Automated background processing performed by Anthropic systems, acting
        without a user or customer credential.

        - `type: optional "system_actor"`

          default: system_actor

        - `service: optional string or null`

          Name of the automated process that performed the action, when known.

      - `AgentActor object`

        An agent acting under its own identity rather than a user's.

        - `type: optional "agent_actor"`

          default: agent_actor

        - `agent_id: string`

          The agent's ID, such as "cagt_01HX...".

      - `AdminAPIKeyActor object`

        - `type: optional "admin_api_key_actor"`

          default: admin_api_key_actor

        - `admin_api_key_id: string`

        - `ip_address: string`

        - `user_agent: string`

      - `ServiceAccountActor object`

        - `type: optional "service_account_actor"`

          default: service_account_actor

        - `ip_address: string`

        - `service_account_id: string`

        - `user_agent: string`

      - `ScimDirectorySyncActor object`

        - `type: optional "scim_directory_sync_actor"`

          default: scim_directory_sync_actor

        - `directory_id: string`

        - `workos_event_id: string`

        - `idp_connection_type: optional string or null`

      - `FederatedIdentityActor object`

        A federated external workload authenticated via a verified OIDC token.

        Carries the verified issuer, subject, and audience claims from the
        presented JWT.

        - `type: optional "federated_identity_actor"`

          default: federated_identity_actor

        - `issuer: string`

        - `subject: string`

        - `audience: optional array of string`

        - `ip_address: optional string or null`

        - `user_agent: optional string or null`

      - `FederatedActor object`

        An external identity asserted by a trusted provider — a cloud-provider
        gateway or a customer-registered federation issuer — acting without an
        Anthropic-provisioned account or service account.

        - `type: optional "federated_actor"`

          default: federated_actor

        - `provider: Aws or Azure or Gcp or Oidc`

          - `Aws object`

            Asserting party: the AWS account the organization is bound to.

            - `type: optional "aws"`

              default: aws

            - `account_id: string`

            - `signed_principal: string`

              The AWS-signed ARN of the IAM principal that requested the token.

          - `Azure object`

            Asserting party: the Azure subscription the organization is bound to.

            - `type: optional "azure"`

              default: azure

            - `subscription_id: string`

          - `Gcp object`

            Asserting party: the GCP project the organization is bound to.

            - `type: optional "gcp"`

              default: gcp

            - `project_number: string`

          - `Oidc object`

            Asserting party: a customer-registered OIDC federation issuer.

            - `type: optional "oidc"`

              default: oidc

            - `issuer: optional string or null`

              The federation issuer's URL. Null when the presented credential failed verification.

        - `ip_address: optional string or null`

        - `subject: optional string or null`

          The provider's verified identifier for the caller; its form depends on the provider.

        - `user_agent: optional string or null`

      - `AttestedDeviceActor object`

        An attested mobile device authenticated via Apple App Attest.

        - `type: optional "attested_device_actor"`

          default: attested_device_actor

        - `external_client_id: string`

        - `kid_hash: string`

        - `ip_address: optional string or null`

        - `user_agent: optional string or null`

    - `id: optional string`

      Unique identifier for the activity e.g. 'activity_abcd1234'

    - `created_at: optional string`

      When this activity occurred.

      format: date-time

    - `organization_id: optional string or null`

      Organization ID this activity is associated with

    - `organization_uuid: optional string or null`

      Organization UUID where the activity occurred. Null when the activity is not tied to an organization (for example, login and logout events or calls to the Compliance API).

  - `AccountMigrationCompleted object`

    A personal Claude account's migration into the organization finished: the migrated data is now part of the organization.

    - `type: optional "account_migration_completed"`

      default: account_migration_completed

    - `account_migration_id: string`

      Tagged ID of the migration, e.g. "amig_...", matching the account_migration_started activity that opened it.

    - `actor: APIActor or UserActor or UnauthenticatedUserActor or 9 more`

      - `APIActor object`

        - `type: optional "api_actor"`

          default: api_actor

        - `api_key_id: string`

        - `ip_address: string`

        - `user_agent: string`

      - `UserActor object`

        - `type: optional "user_actor"`

          default: user_actor

        - `email_address: string`

          format: email

        - `ip_address: string`

        - `user_agent: string`

        - `user_id: string`

      - `UnauthenticatedUserActor object`

        - `type: optional "unauthenticated_user_actor"`

          default: unauthenticated_user_actor

        - `ip_address: string`

        - `user_agent: string`

        - `unauthenticated_email_address: optional string or null`

          format: email

      - `AnthropicActor object`

        - `type: optional "anthropic_actor"`

          default: anthropic_actor

        - `email_address: optional string or null`

          format: email

      - `SystemActor object`

        Automated background processing performed by Anthropic systems, acting
        without a user or customer credential.

        - `type: optional "system_actor"`

          default: system_actor

        - `service: optional string or null`

          Name of the automated process that performed the action, when known.

      - `AgentActor object`

        An agent acting under its own identity rather than a user's.

        - `type: optional "agent_actor"`

          default: agent_actor

        - `agent_id: string`

          The agent's ID, such as "cagt_01HX...".

      - `AdminAPIKeyActor object`

        - `type: optional "admin_api_key_actor"`

          default: admin_api_key_actor

        - `admin_api_key_id: string`

        - `ip_address: string`

        - `user_agent: string`

      - `ServiceAccountActor object`

        - `type: optional "service_account_actor"`

          default: service_account_actor

        - `ip_address: string`

        - `service_account_id: string`

        - `user_agent: string`

      - `ScimDirectorySyncActor object`

        - `type: optional "scim_directory_sync_actor"`

          default: scim_directory_sync_actor

        - `directory_id: string`

        - `workos_event_id: string`

        - `idp_connection_type: optional string or null`

      - `FederatedIdentityActor object`

        A federated external workload authenticated via a verified OIDC token.

        Carries the verified issuer, subject, and audience claims from the
        presented JWT.

        - `type: optional "federated_identity_actor"`

          default: federated_identity_actor

        - `issuer: string`

        - `subject: string`

        - `audience: optional array of string`

        - `ip_address: optional string or null`

        - `user_agent: optional string or null`

      - `FederatedActor object`

        An external identity asserted by a trusted provider — a cloud-provider
        gateway or a customer-registered federation issuer — acting without an
        Anthropic-provisioned account or service account.

        - `type: optional "federated_actor"`

          default: federated_actor

        - `provider: Aws or Azure or Gcp or Oidc`

          - `Aws object`

            Asserting party: the AWS account the organization is bound to.

            - `type: optional "aws"`

              default: aws

            - `account_id: string`

            - `signed_principal: string`

              The AWS-signed ARN of the IAM principal that requested the token.

          - `Azure object`

            Asserting party: the Azure subscription the organization is bound to.

            - `type: optional "azure"`

              default: azure

            - `subscription_id: string`

          - `Gcp object`

            Asserting party: the GCP project the organization is bound to.

            - `type: optional "gcp"`

              default: gcp

            - `project_number: string`

          - `Oidc object`

            Asserting party: a customer-registered OIDC federation issuer.

            - `type: optional "oidc"`

              default: oidc

            - `issuer: optional string or null`

              The federation issuer's URL. Null when the presented credential failed verification.

        - `ip_address: optional string or null`

        - `subject: optional string or null`

          The provider's verified identifier for the caller; its form depends on the provider.

        - `user_agent: optional string or null`

      - `AttestedDeviceActor object`

        An attested mobile device authenticated via Apple App Attest.

        - `type: optional "attested_device_actor"`

          default: attested_device_actor

        - `external_client_id: string`

        - `kid_hash: string`

        - `ip_address: optional string or null`

        - `user_agent: optional string or null`

    - `id: optional string`

      Unique identifier for the activity e.g. 'activity_abcd1234'

    - `created_at: optional string`

      When this activity occurred.

      format: date-time

    - `migrated_user_email: optional string or null`

      Email address of the user whose personal account was migrated, when known.

    - `migrated_user_id: optional string or null`

      Tagged ID of the user whose personal account was migrated, e.g. "user_...", when known.

    - `organization_id: optional string or null`

      Organization ID this activity is associated with

    - `organization_uuid: optional string or null`

      Organization UUID where the activity occurred. Null when the activity is not tied to an organization (for example, login and logout events or calls to the Compliance API).

  - `AccountMigrationFailed object`

    A personal Claude account's migration into the organization did not complete.

    - `type: optional "account_migration_failed"`

      default: account_migration_failed

    - `account_migration_id: string`

      Tagged ID of the migration, e.g. "amig_...", matching the account_migration_started activity that opened it, if one was recorded; a later retry is a new migration with its own ID.

    - `actor: APIActor or UserActor or UnauthenticatedUserActor or 9 more`

      - `APIActor object`

        - `type: optional "api_actor"`

          default: api_actor

        - `api_key_id: string`

        - `ip_address: string`

        - `user_agent: string`

      - `UserActor object`

        - `type: optional "user_actor"`

          default: user_actor

        - `email_address: string`

          format: email

        - `ip_address: string`

        - `user_agent: string`

        - `user_id: string`

      - `UnauthenticatedUserActor object`

        - `type: optional "unauthenticated_user_actor"`

          default: unauthenticated_user_actor

        - `ip_address: string`

        - `user_agent: string`

        - `unauthenticated_email_address: optional string or null`

          format: email

      - `AnthropicActor object`

        - `type: optional "anthropic_actor"`

          default: anthropic_actor

        - `email_address: optional string or null`

          format: email

      - `SystemActor object`

        Automated background processing performed by Anthropic systems, acting
        without a user or customer credential.

        - `type: optional "system_actor"`

          default: system_actor

        - `service: optional string or null`

          Name of the automated process that performed the action, when known.

      - `AgentActor object`

        An agent acting under its own identity rather than a user's.

        - `type: optional "agent_actor"`

          default: agent_actor

        - `agent_id: string`

          The agent's ID, such as "cagt_01HX...".

      - `AdminAPIKeyActor object`

        - `type: optional "admin_api_key_actor"`

          default: admin_api_key_actor

        - `admin_api_key_id: string`

        - `ip_address: string`

        - `user_agent: string`

      - `ServiceAccountActor object`

        - `type: optional "service_account_actor"`

          default: service_account_actor

        - `ip_address: string`

        - `service_account_id: string`

        - `user_agent: string`

      - `ScimDirectorySyncActor object`

        - `type: optional "scim_directory_sync_actor"`

          default: scim_directory_sync_actor

        - `directory_id: string`

        - `workos_event_id: string`

        - `idp_connection_type: optional string or null`

      - `FederatedIdentityActor object`

        A federated external workload authenticated via a verified OIDC token.

        Carries the verified issuer, subject, and audience claims from the
        presented JWT.

        - `type: optional "federated_identity_actor"`

          default: federated_identity_actor

        - `issuer: string`

        - `subject: string`

        - `audience: optional array of string`

        - `ip_address: optional string or null`

        - `user_agent: optional string or null`

      - `FederatedActor object`

        An external identity asserted by a trusted provider — a cloud-provider
        gateway or a customer-registered federation issuer — acting without an
        Anthropic-provisioned account or service account.

        - `type: optional "federated_actor"`

          default: federated_actor

        - `provider: Aws or Azure or Gcp or Oidc`

          - `Aws object`

            Asserting party: the AWS account the organization is bound to.

            - `type: optional "aws"`

              default: aws

            - `account_id: string`

            - `signed_principal: string`

              The AWS-signed ARN of the IAM principal that requested the token.

          - `Azure object`

            Asserting party: the Azure subscription the organization is bound to.

            - `type: optional "azure"`

              default: azure

            - `subscription_id: string`

          - `Gcp object`

            Asserting party: the GCP project the organization is bound to.

            - `type: optional "gcp"`

              default: gcp

            - `project_number: string`

          - `Oidc object`

            Asserting party: a customer-registered OIDC federation issuer.

            - `type: optional "oidc"`

              default: oidc

            - `issuer: optional string or null`

              The federation issuer's URL. Null when the presented credential failed verification.

        - `ip_address: optional string or null`

        - `subject: optional string or null`

          The provider's verified identifier for the caller; its form depends on the provider.

        - `user_agent: optional string or null`

      - `AttestedDeviceActor object`

        An attested mobile device authenticated via Apple App Attest.

        - `type: optional "attested_device_actor"`

          default: attested_device_actor

        - `external_client_id: string`

        - `kid_hash: string`

        - `ip_address: optional string or null`

        - `user_agent: optional string or null`

    - `id: optional string`

      Unique identifier for the activity e.g. 'activity_abcd1234'

    - `created_at: optional string`

      When this activity occurred.

      format: date-time

    - `failure_reasons: optional array of "already_member_of_target" or "already_migrating" or "anthropic_staff_action" or 12 more`

      Why the migration did not complete, each reason listed once. In these values "source" is the member's personal account and "target" is this organization. "source_equals_target", "source_not_personal_org", "user_not_member_of_source" and "user_not_sole_member_of_source": the account is not a single-member personal account that can be migrated. "target_not_enterprise_org": this organization's plan does not accept the migration. "already_member_of_target": the migration already happened. "target_membership_not_provisioned" and "target_membership_unassigned_no_seats": the member has no usable seat in this organization. "already_migrating": another migration of the same account is in progress. "source_too_large": the personal account holds more data than a migration can move. "target_became_inactive": this organization became inactive before the migration finished. "migration_failed": an error stopped the migration. "anthropic_staff_action": Anthropic staff stopped the migration. "migration_blocked_redacted": stands in for every reason that is not shared with the organization. Values may be added over time; treat an unrecognized value as a generic failure. "unspecified" is never emitted.

      - `"already_member_of_target"`

      - `"already_migrating"`

      - `"anthropic_staff_action"`

      - `"migration_blocked_redacted"`

      - `"migration_failed"`

      - `"source_equals_target"`

      - `"source_not_personal_org"`

      - `"source_too_large"`

      - `"target_became_inactive"`

      - `"target_membership_not_provisioned"`

      - `"target_membership_unassigned_no_seats"`

      - `"target_not_enterprise_org"`

      - `"unspecified"`

      - `"user_not_member_of_source"`

      - `"user_not_sole_member_of_source"`

    - `migrated_user_email: optional string or null`

      Email address of the user whose personal account was being migrated, when known.

    - `migrated_user_id: optional string or null`

      Tagged ID of the user whose personal account was being migrated, e.g. "user_...", when known.

    - `organization_id: optional string or null`

      Organization ID this activity is associated with

    - `organization_uuid: optional string or null`

      Organization UUID where the activity occurred. Null when the activity is not tied to an organization (for example, login and logout events or calls to the Compliance API).

  - `AccountMigrationStarted object`

    A personal Claude account began migrating into the organization: its data, including conversations, projects and files, is being moved from the member's personal account into this organization.

    - `type: optional "account_migration_started"`

      default: account_migration_started

    - `account_migration_id: string`

      Tagged ID of the migration, e.g. "amig_...". The same ID appears on the completed or failed activity that closes the migration, when one is recorded.

    - `actor: APIActor or UserActor or UnauthenticatedUserActor or 9 more`

      - `APIActor object`

        - `type: optional "api_actor"`

          default: api_actor

        - `api_key_id: string`

        - `ip_address: string`

        - `user_agent: string`

      - `UserActor object`

        - `type: optional "user_actor"`

          default: user_actor

        - `email_address: string`

          format: email

        - `ip_address: string`

        - `user_agent: string`

        - `user_id: string`

      - `UnauthenticatedUserActor object`

        - `type: optional "unauthenticated_user_actor"`

          default: unauthenticated_user_actor

        - `ip_address: string`

        - `user_agent: string`

        - `unauthenticated_email_address: optional string or null`

          format: email

      - `AnthropicActor object`

        - `type: optional "anthropic_actor"`

          default: anthropic_actor

        - `email_address: optional string or null`

          format: email

      - `SystemActor object`

        Automated background processing performed by Anthropic systems, acting
        without a user or customer credential.

        - `type: optional "system_actor"`

          default: system_actor

        - `service: optional string or null`

          Name of the automated process that performed the action, when known.

      - `AgentActor object`

        An agent acting under its own identity rather than a user's.

        - `type: optional "agent_actor"`

          default: agent_actor

        - `agent_id: string`

          The agent's ID, such as "cagt_01HX...".

      - `AdminAPIKeyActor object`

        - `type: optional "admin_api_key_actor"`

          default: admin_api_key_actor

        - `admin_api_key_id: string`

        - `ip_address: string`

        - `user_agent: string`

      - `ServiceAccountActor object`

        - `type: optional "service_account_actor"`

          default: service_account_actor

        - `ip_address: string`

        - `service_account_id: string`

        - `user_agent: string`

      - `ScimDirectorySyncActor object`

        - `type: optional "scim_directory_sync_actor"`

          default: scim_directory_sync_actor

        - `directory_id: string`

        - `workos_event_id: string`

        - `idp_connection_type: optional string or null`

      - `FederatedIdentityActor object`

        A federated external workload authenticated via a verified OIDC token.

        Carries the verified issuer, subject, and audience claims from the
        presented JWT.

        - `type: optional "federated_identity_actor"`

          default: federated_identity_actor

        - `issuer: string`

        - `subject: string`

        - `audience: optional array of string`

        - `ip_address: optional string or null`

        - `user_agent: optional string or null`

      - `FederatedActor object`

        An external identity asserted by a trusted provider — a cloud-provider
        gateway or a customer-registered federation issuer — acting without an
        Anthropic-provisioned account or service account.

        - `type: optional "federated_actor"`

          default: federated_actor

        - `provider: Aws or Azure or Gcp or Oidc`

          - `Aws object`

            Asserting party: the AWS account the organization is bound to.

            - `type: optional "aws"`

              default: aws

            - `account_id: string`

            - `signed_principal: string`

              The AWS-signed ARN of the IAM principal that requested the token.

          - `Azure object`

            Asserting party: the Azure subscription the organization is bound to.

            - `type: optional "azure"`

              default: azure

            - `subscription_id: string`

          - `Gcp object`

            Asserting party: the GCP project the organization is bound to.

            - `type: optional "gcp"`

              default: gcp

            - `project_number: string`

          - `Oidc object`

            Asserting party: a customer-registered OIDC federation issuer.

            - `type: optional "oidc"`

              default: oidc

            - `issuer: optional string or null`

              The federation issuer's URL. Null when the presented credential failed verification.

        - `ip_address: optional string or null`

        - `subject: optional string or null`

          The provider's verified identifier for the caller; its form depends on the provider.

        - `user_agent: optional string or null`

      - `AttestedDeviceActor object`

        An attested mobile device authenticated via Apple App Attest.

        - `type: optional "attested_device_actor"`

          default: attested_device_actor

        - `external_client_id: string`

        - `kid_hash: string`

        - `ip_address: optional string or null`

        - `user_agent: optional string or null`

    - `migrated_user_email: string`

      Email address of the user whose personal account is being migrated.

    - `migrated_user_id: string`

      Tagged ID of the user whose personal account is being migrated, e.g. "user_...".

    - `id: optional string`

      Unique identifier for the activity e.g. 'activity_abcd1234'

    - `created_at: optional string`

      When this activity occurred.

      format: date-time

    - `organization_id: optional string or null`

      Organization ID this activity is associated with

    - `organization_uuid: optional string or null`

      Organization UUID where the activity occurred. Null when the activity is not tied to an organization (for example, login and logout events or calls to the Compliance API).

  - `AdminAPIKeyCreated object`

    An admin API key was created.

    - `type: optional "admin_api_key_created"`

      default: admin_api_key_created

    - `actor: APIActor or UserActor or UnauthenticatedUserActor or 9 more`

      - `APIActor object`

        - `type: optional "api_actor"`

          default: api_actor

        - `api_key_id: string`

        - `ip_address: string`

        - `user_agent: string`

      - `UserActor object`

        - `type: optional "user_actor"`

          default: user_actor

        - `email_address: string`

          format: email

        - `ip_address: string`

        - `user_agent: string`

        - `user_id: string`

      - `UnauthenticatedUserActor object`

        - `type: optional "unauthenticated_user_actor"`

          default: unauthenticated_user_actor

        - `ip_address: string`

        - `user_agent: string`

        - `unauthenticated_email_address: optional string or null`

          format: email

      - `AnthropicActor object`

        - `type: optional "anthropic_actor"`

          default: anthropic_actor

        - `email_address: optional string or null`

          format: email

      - `SystemActor object`

        Automated background processing performed by Anthropic systems, acting
        without a user or customer credential.

        - `type: optional "system_actor"`

          default: system_actor

        - `service: optional string or null`

          Name of the automated process that performed the action, when known.

      - `AgentActor object`

        An agent acting under its own identity rather than a user's.

        - `type: optional "agent_actor"`

          default: agent_actor

        - `agent_id: string`

          The agent's ID, such as "cagt_01HX...".

      - `AdminAPIKeyActor object`

        - `type: optional "admin_api_key_actor"`

          default: admin_api_key_actor

        - `admin_api_key_id: string`

        - `ip_address: string`

        - `user_agent: string`

      - `ServiceAccountActor object`

        - `type: optional "service_account_actor"`

          default: service_account_actor

        - `ip_address: string`

        - `service_account_id: string`

        - `user_agent: string`

      - `ScimDirectorySyncActor object`

        - `type: optional "scim_directory_sync_actor"`

          default: scim_directory_sync_actor

        - `directory_id: string`

        - `workos_event_id: string`

        - `idp_connection_type: optional string or null`

      - `FederatedIdentityActor object`

        A federated external workload authenticated via a verified OIDC token.

        Carries the verified issuer, subject, and audience claims from the
        presented JWT.

        - `type: optional "federated_identity_actor"`

          default: federated_identity_actor

        - `issuer: string`

        - `subject: string`

        - `audience: optional array of string`

        - `ip_address: optional string or null`

        - `user_agent: optional string or null`

      - `FederatedActor object`

        An external identity asserted by a trusted provider — a cloud-provider
        gateway or a customer-registered federation issuer — acting without an
        Anthropic-provisioned account or service account.

        - `type: optional "federated_actor"`

          default: federated_actor

        - `provider: Aws or Azure or Gcp or Oidc`

          - `Aws object`

            Asserting party: the AWS account the organization is bound to.

            - `type: optional "aws"`

              default: aws

            - `account_id: string`

            - `signed_principal: string`

              The AWS-signed ARN of the IAM principal that requested the token.

          - `Azure object`

            Asserting party: the Azure subscription the organization is bound to.

            - `type: optional "azure"`

              default: azure

            - `subscription_id: string`

          - `Gcp object`

            Asserting party: the GCP project the organization is bound to.

            - `type: optional "gcp"`

              default: gcp

            - `project_number: string`

          - `Oidc object`

            Asserting party: a customer-registered OIDC federation issuer.

            - `type: optional "oidc"`

              default: oidc

            - `issuer: optional string or null`

              The federation issuer's URL. Null when the presented credential failed verification.

        - `ip_address: optional string or null`

        - `subject: optional string or null`

          The provider's verified identifier for the caller; its form depends on the provider.

        - `user_agent: optional string or null`

      - `AttestedDeviceActor object`

        An attested mobile device authenticated via Apple App Attest.

        - `type: optional "attested_device_actor"`

          default: attested_device_actor

        - `external_client_id: string`

        - `kid_hash: string`

        - `ip_address: optional string or null`

        - `user_agent: optional string or null`

    - `admin_api_key_id: string`

      Tagged ID of the created admin API key

    - `id: optional string`

      Unique identifier for the activity e.g. 'activity_abcd1234'

    - `created_at: optional string`

      When this activity occurred.

      format: date-time

    - `organization_id: optional string or null`

      Organization ID this activity is associated with

    - `organization_uuid: optional string or null`

      Organization UUID where the activity occurred. Null when the activity is not tied to an organization (for example, login and logout events or calls to the Compliance API).

    - `scopes: optional array of string`

      Scopes granted to the key (empty for legacy non-scoped admin keys)

  - `AdminAPIKeyDeleted object`

    An admin API key was deleted.

    - `type: optional "admin_api_key_deleted"`

      default: admin_api_key_deleted

    - `actor: APIActor or UserActor or UnauthenticatedUserActor or 9 more`

      - `APIActor object`

        - `type: optional "api_actor"`

          default: api_actor

        - `api_key_id: string`

        - `ip_address: string`

        - `user_agent: string`

      - `UserActor object`

        - `type: optional "user_actor"`

          default: user_actor

        - `email_address: string`

          format: email

        - `ip_address: string`

        - `user_agent: string`

        - `user_id: string`

      - `UnauthenticatedUserActor object`

        - `type: optional "unauthenticated_user_actor"`

          default: unauthenticated_user_actor

        - `ip_address: string`

        - `user_agent: string`

        - `unauthenticated_email_address: optional string or null`

          format: email

      - `AnthropicActor object`

        - `type: optional "anthropic_actor"`

          default: anthropic_actor

        - `email_address: optional string or null`

          format: email

      - `SystemActor object`

        Automated background processing performed by Anthropic systems, acting
        without a user or customer credential.

        - `type: optional "system_actor"`

          default: system_actor

        - `service: optional string or null`

          Name of the automated process that performed the action, when known.

      - `AgentActor object`

        An agent acting under its own identity rather than a user's.

        - `type: optional "agent_actor"`

          default: agent_actor

        - `agent_id: string`

          The agent's ID, such as "cagt_01HX...".

      - `AdminAPIKeyActor object`

        - `type: optional "admin_api_key_actor"`

          default: admin_api_key_actor

        - `admin_api_key_id: string`

        - `ip_address: string`

        - `user_agent: string`

      - `ServiceAccountActor object`

        - `type: optional "service_account_actor"`

          default: service_account_actor

        - `ip_address: string`

        - `service_account_id: string`

        - `user_agent: string`

      - `ScimDirectorySyncActor object`

        - `type: optional "scim_directory_sync_actor"`

          default: scim_directory_sync_actor

        - `directory_id: string`

        - `workos_event_id: string`

        - `idp_connection_type: optional string or null`

      - `FederatedIdentityActor object`

        A federated external workload authenticated via a verified OIDC token.

        Carries the verified issuer, subject, and audience claims from the
        presented JWT.

        - `type: optional "federated_identity_actor"`

          default: federated_identity_actor

        - `issuer: string`

        - `subject: string`

        - `audience: optional array of string`

        - `ip_address: optional string or null`

        - `user_agent: optional string or null`

      - `FederatedActor object`

        An external identity asserted by a trusted provider — a cloud-provider
        gateway or a customer-registered federation issuer — acting without an
        Anthropic-provisioned account or service account.

        - `type: optional "federated_actor"`

          default: federated_actor

        - `provider: Aws or Azure or Gcp or Oidc`

          - `Aws object`

            Asserting party: the AWS account the organization is bound to.

            - `type: optional "aws"`

              default: aws

            - `account_id: string`

            - `signed_principal: string`

              The AWS-signed ARN of the IAM principal that requested the token.

          - `Azure object`

            Asserting party: the Azure subscription the organization is bound to.

            - `type: optional "azure"`

              default: azure

            - `subscription_id: string`

          - `Gcp object`

            Asserting party: the GCP project the organization is bound to.

            - `type: optional "gcp"`

              default: gcp

            - `project_number: string`

          - `Oidc object`

            Asserting party: a customer-registered OIDC federation issuer.

            - `type: optional "oidc"`

              default: oidc

            - `issuer: optional string or null`

              The federation issuer's URL. Null when the presented credential failed verification.

        - `ip_address: optional string or null`

        - `subject: optional string or null`

          The provider's verified identifier for the caller; its form depends on the provider.

        - `user_agent: optional string or null`

      - `AttestedDeviceActor object`

        An attested mobile device authenticated via Apple App Attest.

        - `type: optional "attested_device_actor"`

          default: attested_device_actor

        - `external_client_id: string`

        - `kid_hash: string`

        - `ip_address: optional string or null`

        - `user_agent: optional string or null`

    - `admin_api_key_id: string`

      Tagged ID of the deleted admin API key

    - `id: optional string`

      Unique identifier for the activity e.g. 'activity_abcd1234'

    - `created_at: optional string`

      When this activity occurred.

      format: date-time

    - `organization_id: optional string or null`

      Organization ID this activity is associated with

    - `organization_uuid: optional string or null`

      Organization UUID where the activity occurred. Null when the activity is not tied to an organization (for example, login and logout events or calls to the Compliance API).

  - `AdminAPIKeyUpdated object`

    An admin API key was updated (renamed or activated/deactivated).

    - `type: optional "admin_api_key_updated"`

      default: admin_api_key_updated

    - `actor: APIActor or UserActor or UnauthenticatedUserActor or 9 more`

      - `APIActor object`

        - `type: optional "api_actor"`

          default: api_actor

        - `api_key_id: string`

        - `ip_address: string`

        - `user_agent: string`

      - `UserActor object`

        - `type: optional "user_actor"`

          default: user_actor

        - `email_address: string`

          format: email

        - `ip_address: string`

        - `user_agent: string`

        - `user_id: string`

      - `UnauthenticatedUserActor object`

        - `type: optional "unauthenticated_user_actor"`

          default: unauthenticated_user_actor

        - `ip_address: string`

        - `user_agent: string`

        - `unauthenticated_email_address: optional string or null`

          format: email

      - `AnthropicActor object`

        - `type: optional "anthropic_actor"`

          default: anthropic_actor

        - `email_address: optional string or null`

          format: email

      - `SystemActor object`

        Automated background processing performed by Anthropic systems, acting
        without a user or customer credential.

        - `type: optional "system_actor"`

          default: system_actor

        - `service: optional string or null`

          Name of the automated process that performed the action, when known.

      - `AgentActor object`

        An agent acting under its own identity rather than a user's.

        - `type: optional "agent_actor"`

          default: agent_actor

        - `agent_id: string`

          The agent's ID, such as "cagt_01HX...".

      - `AdminAPIKeyActor object`

        - `type: optional "admin_api_key_actor"`

          default: admin_api_key_actor

        - `admin_api_key_id: string`

        - `ip_address: string`

        - `user_agent: string`

      - `ServiceAccountActor object`

        - `type: optional "service_account_actor"`

          default: service_account_actor

        - `ip_address: string`

        - `service_account_id: string`

        - `user_agent: string`

      - `ScimDirectorySyncActor object`

        - `type: optional "scim_directory_sync_actor"`

          default: scim_directory_sync_actor

        - `directory_id: string`

        - `workos_event_id: string`

        - `idp_connection_type: optional string or null`

      - `FederatedIdentityActor object`

        A federated external workload authenticated via a verified OIDC token.

        Carries the verified issuer, subject, and audience claims from the
        presented JWT.

        - `type: optional "federated_identity_actor"`

          default: federated_identity_actor

        - `issuer: string`

        - `subject: string`

        - `audience: optional array of string`

        - `ip_address: optional string or null`

        - `user_agent: optional string or null`

      - `FederatedActor object`

        An external identity asserted by a trusted provider — a cloud-provider
        gateway or a customer-registered federation issuer — acting without an
        Anthropic-provisioned account or service account.

        - `type: optional "federated_actor"`

          default: federated_actor

        - `provider: Aws or Azure or Gcp or Oidc`

          - `Aws object`

            Asserting party: the AWS account the organization is bound to.

            - `type: optional "aws"`

              default: aws

            - `account_id: string`

            - `signed_principal: string`

              The AWS-signed ARN of the IAM principal that requested the token.

          - `Azure object`

            Asserting party: the Azure subscription the organization is bound to.

            - `type: optional "azure"`

              default: azure

            - `subscription_id: string`

          - `Gcp object`

            Asserting party: the GCP project the organization is bound to.

            - `type: optional "gcp"`

              default: gcp

            - `project_number: string`

          - `Oidc object`

            Asserting party: a customer-registered OIDC federation issuer.

            - `type: optional "oidc"`

              default: oidc

            - `issuer: optional string or null`

              The federation issuer's URL. Null when the presented credential failed verification.

        - `ip_address: optional string or null`

        - `subject: optional string or null`

          The provider's verified identifier for the caller; its form depends on the provider.

        - `user_agent: optional string or null`

      - `AttestedDeviceActor object`

        An attested mobile device authenticated via Apple App Attest.

        - `type: optional "attested_device_actor"`

          default: attested_device_actor

        - `external_client_id: string`

        - `kid_hash: string`

        - `ip_address: optional string or null`

        - `user_agent: optional string or null`

    - `admin_api_key_id: string`

      Tagged ID of the updated admin API key

    - `id: optional string`

      Unique identifier for the activity e.g. 'activity_abcd1234'

    - `created_at: optional string`

      When this activity occurred.

      format: date-time

    - `organization_id: optional string or null`

      Organization ID this activity is associated with

    - `organization_uuid: optional string or null`

      Organization UUID where the activity occurred. Null when the activity is not tied to an organization (for example, login and logout events or calls to the Compliance API).

    - `updates: optional array of object`

      The field-level changes applied in this update

      - `type: "name" or "status" or "unspecified"`

        The admin API key field that changed

        - `"name"`

        - `"status"`

        - `"unspecified"`

      - `current_value: string`

        Field value immediately after this change

      - `previous_value: string`

        Field value immediately before this change

  - `AdminConnectorRequestResolved object`

    Admin approved or dismissed pending member requests to enable an MCP connector.

    - `type: optional "admin_connector_request_resolved"`

      default: admin_connector_request_resolved

    - `actor: APIActor or UserActor or UnauthenticatedUserActor or 9 more`

      - `APIActor object`

        - `type: optional "api_actor"`

          default: api_actor

        - `api_key_id: string`

        - `ip_address: string`

        - `user_agent: string`

      - `UserActor object`

        - `type: optional "user_actor"`

          default: user_actor

        - `email_address: string`

          format: email

        - `ip_address: string`

        - `user_agent: string`

        - `user_id: string`

      - `UnauthenticatedUserActor object`

        - `type: optional "unauthenticated_user_actor"`

          default: unauthenticated_user_actor

        - `ip_address: string`

        - `user_agent: string`

        - `unauthenticated_email_address: optional string or null`

          format: email

      - `AnthropicActor object`

        - `type: optional "anthropic_actor"`

          default: anthropic_actor

        - `email_address: optional string or null`

          format: email

      - `SystemActor object`

        Automated background processing performed by Anthropic systems, acting
        without a user or customer credential.

        - `type: optional "system_actor"`

          default: system_actor

        - `service: optional string or null`

          Name of the automated process that performed the action, when known.

      - `AgentActor object`

        An agent acting under its own identity rather than a user's.

        - `type: optional "agent_actor"`

          default: agent_actor

        - `agent_id: string`

          The agent's ID, such as "cagt_01HX...".

      - `AdminAPIKeyActor object`

        - `type: optional "admin_api_key_actor"`

          default: admin_api_key_actor

        - `admin_api_key_id: string`

        - `ip_address: string`

        - `user_agent: string`

      - `ServiceAccountActor object`

        - `type: optional "service_account_actor"`

          default: service_account_actor

        - `ip_address: string`

        - `service_account_id: string`

        - `user_agent: string`

      - `ScimDirectorySyncActor object`

        - `type: optional "scim_directory_sync_actor"`

          default: scim_directory_sync_actor

        - `directory_id: string`

        - `workos_event_id: string`

        - `idp_connection_type: optional string or null`

      - `FederatedIdentityActor object`

        A federated external workload authenticated via a verified OIDC token.

        Carries the verified issuer, subject, and audience claims from the
        presented JWT.

        - `type: optional "federated_identity_actor"`

          default: federated_identity_actor

        - `issuer: string`

        - `subject: string`

        - `audience: optional array of string`

        - `ip_address: optional string or null`

        - `user_agent: optional string or null`

      - `FederatedActor object`

        An external identity asserted by a trusted provider — a cloud-provider
        gateway or a customer-registered federation issuer — acting without an
        Anthropic-provisioned account or service account.

        - `type: optional "federated_actor"`

          default: federated_actor

        - `provider: Aws or Azure or Gcp or Oidc`

          - `Aws object`

            Asserting party: the AWS account the organization is bound to.

            - `type: optional "aws"`

              default: aws

            - `account_id: string`

            - `signed_principal: string`

              The AWS-signed ARN of the IAM principal that requested the token.

          - `Azure object`

            Asserting party: the Azure subscription the organization is bound to.

            - `type: optional "azure"`

              default: azure

            - `subscription_id: string`

          - `Gcp object`

            Asserting party: the GCP project the organization is bound to.

            - `type: optional "gcp"`

              default: gcp

            - `project_number: string`

          - `Oidc object`

            Asserting party: a customer-registered OIDC federation issuer.

            - `type: optional "oidc"`

              default: oidc

            - `issuer: optional string or null`

              The federation issuer's URL. Null when the presented credential failed verification.

        - `ip_address: optional string or null`

        - `subject: optional string or null`

          The provider's verified identifier for the caller; its form depends on the provider.

        - `user_agent: optional string or null`

      - `AttestedDeviceActor object`

        An attested mobile device authenticated via Apple App Attest.

        - `type: optional "attested_device_actor"`

          default: attested_device_actor

        - `external_client_id: string`

        - `kid_hash: string`

        - `ip_address: optional string or null`

        - `user_agent: optional string or null`

    - `decision: "approved" or "dismissed" or "unspecified"`

      - `"approved"`

      - `"dismissed"`

      - `"unspecified"`

    - `mcp_server_id: string`

    - `resolved_count: number`

    - `id: optional string`

      Unique identifier for the activity e.g. 'activity_abcd1234'

    - `created_at: optional string`

      When this activity occurred.

      format: date-time

    - `organization_id: optional string or null`

      Organization ID this activity is associated with

    - `organization_uuid: optional string or null`

      Organization UUID where the activity occurred. Null when the activity is not tied to an organization (for example, login and logout events or calls to the Compliance API).

  - `AdminRequestCreated object`

    Admin request created by an org member (seat upgrade, role upgrade, limit increase, join org, end-user invite).

    - `type: optional "admin_request_created"`

      default: admin_request_created

    - `actor: APIActor or UserActor or UnauthenticatedUserActor or 9 more`

      - `APIActor object`

        - `type: optional "api_actor"`

          default: api_actor

        - `api_key_id: string`

        - `ip_address: string`

        - `user_agent: string`

      - `UserActor object`

        - `type: optional "user_actor"`

          default: user_actor

        - `email_address: string`

          format: email

        - `ip_address: string`

        - `user_agent: string`

        - `user_id: string`

      - `UnauthenticatedUserActor object`

        - `type: optional "unauthenticated_user_actor"`

          default: unauthenticated_user_actor

        - `ip_address: string`

        - `user_agent: string`

        - `unauthenticated_email_address: optional string or null`

          format: email

      - `AnthropicActor object`

        - `type: optional "anthropic_actor"`

          default: anthropic_actor

        - `email_address: optional string or null`

          format: email

      - `SystemActor object`

        Automated background processing performed by Anthropic systems, acting
        without a user or customer credential.

        - `type: optional "system_actor"`

          default: system_actor

        - `service: optional string or null`

          Name of the automated process that performed the action, when known.

      - `AgentActor object`

        An agent acting under its own identity rather than a user's.

        - `type: optional "agent_actor"`

          default: agent_actor

        - `agent_id: string`

          The agent's ID, such as "cagt_01HX...".

      - `AdminAPIKeyActor object`

        - `type: optional "admin_api_key_actor"`

          default: admin_api_key_actor

        - `admin_api_key_id: string`

        - `ip_address: string`

        - `user_agent: string`

      - `ServiceAccountActor object`

        - `type: optional "service_account_actor"`

          default: service_account_actor

        - `ip_address: string`

        - `service_account_id: string`

        - `user_agent: string`

      - `ScimDirectorySyncActor object`

        - `type: optional "scim_directory_sync_actor"`

          default: scim_directory_sync_actor

        - `directory_id: string`

        - `workos_event_id: string`

        - `idp_connection_type: optional string or null`

      - `FederatedIdentityActor object`

        A federated external workload authenticated via a verified OIDC token.

        Carries the verified issuer, subject, and audience claims from the
        presented JWT.

        - `type: optional "federated_identity_actor"`

          default: federated_identity_actor

        - `issuer: string`

        - `subject: string`

        - `audience: optional array of string`

        - `ip_address: optional string or null`

        - `user_agent: optional string or null`

      - `FederatedActor object`

        An external identity asserted by a trusted provider — a cloud-provider
        gateway or a customer-registered federation issuer — acting without an
        Anthropic-provisioned account or service account.

        - `type: optional "federated_actor"`

          default: federated_actor

        - `provider: Aws or Azure or Gcp or Oidc`

          - `Aws object`

            Asserting party: the AWS account the organization is bound to.

            - `type: optional "aws"`

              default: aws

            - `account_id: string`

            - `signed_principal: string`

              The AWS-signed ARN of the IAM principal that requested the token.

          - `Azure object`

            Asserting party: the Azure subscription the organization is bound to.

            - `type: optional "azure"`

              default: azure

            - `subscription_id: string`

          - `Gcp object`

            Asserting party: the GCP project the organization is bound to.

            - `type: optional "gcp"`

              default: gcp

            - `project_number: string`

          - `Oidc object`

            Asserting party: a customer-registered OIDC federation issuer.

            - `type: optional "oidc"`

              default: oidc

            - `issuer: optional string or null`

              The federation issuer's URL. Null when the presented credential failed verification.

        - `ip_address: optional string or null`

        - `subject: optional string or null`

          The provider's verified identifier for the caller; its form depends on the provider.

        - `user_agent: optional string or null`

      - `AttestedDeviceActor object`

        An attested mobile device authenticated via Apple App Attest.

        - `type: optional "attested_device_actor"`

          default: attested_device_actor

        - `external_client_id: string`

        - `kid_hash: string`

        - `ip_address: optional string or null`

        - `user_agent: optional string or null`

    - `request_type: string`

    - `id: optional string`

      Unique identifier for the activity e.g. 'activity_abcd1234'

    - `created_at: optional string`

      When this activity occurred.

      format: date-time

    - `organization_id: optional string or null`

      Organization ID this activity is associated with

    - `organization_uuid: optional string or null`

      Organization UUID where the activity occurred. Null when the activity is not tied to an organization (for example, login and logout events or calls to the Compliance API).

  - `AdminRequestResolved object`

    A member's request for admin action, such as a request for the Developer role, was approved or dismissed. Recorded even when the decision changed nothing else about the member.

    - `type: optional "admin_request_resolved"`

      default: admin_request_resolved

    - `actor: APIActor or UserActor or UnauthenticatedUserActor or 9 more`

      - `APIActor object`

        - `type: optional "api_actor"`

          default: api_actor

        - `api_key_id: string`

        - `ip_address: string`

        - `user_agent: string`

      - `UserActor object`

        - `type: optional "user_actor"`

          default: user_actor

        - `email_address: string`

          format: email

        - `ip_address: string`

        - `user_agent: string`

        - `user_id: string`

      - `UnauthenticatedUserActor object`

        - `type: optional "unauthenticated_user_actor"`

          default: unauthenticated_user_actor

        - `ip_address: string`

        - `user_agent: string`

        - `unauthenticated_email_address: optional string or null`

          format: email

      - `AnthropicActor object`

        - `type: optional "anthropic_actor"`

          default: anthropic_actor

        - `email_address: optional string or null`

          format: email

      - `SystemActor object`

        Automated background processing performed by Anthropic systems, acting
        without a user or customer credential.

        - `type: optional "system_actor"`

          default: system_actor

        - `service: optional string or null`

          Name of the automated process that performed the action, when known.

      - `AgentActor object`

        An agent acting under its own identity rather than a user's.

        - `type: optional "agent_actor"`

          default: agent_actor

        - `agent_id: string`

          The agent's ID, such as "cagt_01HX...".

      - `AdminAPIKeyActor object`

        - `type: optional "admin_api_key_actor"`

          default: admin_api_key_actor

        - `admin_api_key_id: string`

        - `ip_address: string`

        - `user_agent: string`

      - `ServiceAccountActor object`

        - `type: optional "service_account_actor"`

          default: service_account_actor

        - `ip_address: string`

        - `service_account_id: string`

        - `user_agent: string`

      - `ScimDirectorySyncActor object`

        - `type: optional "scim_directory_sync_actor"`

          default: scim_directory_sync_actor

        - `directory_id: string`

        - `workos_event_id: string`

        - `idp_connection_type: optional string or null`

      - `FederatedIdentityActor object`

        A federated external workload authenticated via a verified OIDC token.

        Carries the verified issuer, subject, and audience claims from the
        presented JWT.

        - `type: optional "federated_identity_actor"`

          default: federated_identity_actor

        - `issuer: string`

        - `subject: string`

        - `audience: optional array of string`

        - `ip_address: optional string or null`

        - `user_agent: optional string or null`

      - `FederatedActor object`

        An external identity asserted by a trusted provider — a cloud-provider
        gateway or a customer-registered federation issuer — acting without an
        Anthropic-provisioned account or service account.

        - `type: optional "federated_actor"`

          default: federated_actor

        - `provider: Aws or Azure or Gcp or Oidc`

          - `Aws object`

            Asserting party: the AWS account the organization is bound to.

            - `type: optional "aws"`

              default: aws

            - `account_id: string`

            - `signed_principal: string`

              The AWS-signed ARN of the IAM principal that requested the token.

          - `Azure object`

            Asserting party: the Azure subscription the organization is bound to.

            - `type: optional "azure"`

              default: azure

            - `subscription_id: string`

          - `Gcp object`

            Asserting party: the GCP project the organization is bound to.

            - `type: optional "gcp"`

              default: gcp

            - `project_number: string`

          - `Oidc object`

            Asserting party: a customer-registered OIDC federation issuer.

            - `type: optional "oidc"`

              default: oidc

            - `issuer: optional string or null`

              The federation issuer's URL. Null when the presented credential failed verification.

        - `ip_address: optional string or null`

        - `subject: optional string or null`

          The provider's verified identifier for the caller; its form depends on the provider.

        - `user_agent: optional string or null`

      - `AttestedDeviceActor object`

        An attested mobile device authenticated via Apple App Attest.

        - `type: optional "attested_device_actor"`

          default: attested_device_actor

        - `external_client_id: string`

        - `kid_hash: string`

        - `ip_address: optional string or null`

        - `user_agent: optional string or null`

    - `admin_request_id: string`

      Tagged ID (adrq_...) of the request that was answered.

    - `decision: "approved" or "dismissed" or "unspecified"`

      Whether the request was approved or dismissed.

      - `"approved"`

      - `"dismissed"`

      - `"unspecified"`

    - `request_type: string`

      The kind of request that was answered, for example "role_upgrade".

    - `id: optional string`

      Unique identifier for the activity e.g. 'activity_abcd1234'

    - `created_at: optional string`

      When this activity occurred.

      format: date-time

    - `organization_id: optional string or null`

      Organization ID this activity is associated with

    - `organization_uuid: optional string or null`

      Organization UUID where the activity occurred. Null when the activity is not tied to an organization (for example, login and logout events or calls to the Compliance API).

    - `requested_role: optional string or null`

      The role the member asked for, when the request was for a role.

    - `requester_user_id: optional string or null`

      The member who filed the request; unset for request types filed by no member account.

    - `resolution: optional "decision" or "unspecified" or null`

      How the request was resolved. `decision`: an admin of the organization approved or dismissed it. Omitted on records stored before this field existed. Values may be added over time.

      - `"decision"`

      - `"unspecified"`

  - `AdminSetupChecklistStepDelegated object`

    A step of the Claude Enterprise admin setup checklist was delegated to a teammate — an organization member, or an email address that has not joined the organization yet — replacing any earlier delegation of that step.

    - `type: optional "admin_setup_checklist_step_delegated"`

      default: admin_setup_checklist_step_delegated

    - `actor: APIActor or UserActor or UnauthenticatedUserActor or 9 more`

      - `APIActor object`

        - `type: optional "api_actor"`

          default: api_actor

        - `api_key_id: string`

        - `ip_address: string`

        - `user_agent: string`

      - `UserActor object`

        - `type: optional "user_actor"`

          default: user_actor

        - `email_address: string`

          format: email

        - `ip_address: string`

        - `user_agent: string`

        - `user_id: string`

      - `UnauthenticatedUserActor object`

        - `type: optional "unauthenticated_user_actor"`

          default: unauthenticated_user_actor

        - `ip_address: string`

        - `user_agent: string`

        - `unauthenticated_email_address: optional string or null`

          format: email

      - `AnthropicActor object`

        - `type: optional "anthropic_actor"`

          default: anthropic_actor

        - `email_address: optional string or null`

          format: email

      - `SystemActor object`

        Automated background processing performed by Anthropic systems, acting
        without a user or customer credential.

        - `type: optional "system_actor"`

          default: system_actor

        - `service: optional string or null`

          Name of the automated process that performed the action, when known.

      - `AgentActor object`

        An agent acting under its own identity rather than a user's.

        - `type: optional "agent_actor"`

          default: agent_actor

        - `agent_id: string`

          The agent's ID, such as "cagt_01HX...".

      - `AdminAPIKeyActor object`

        - `type: optional "admin_api_key_actor"`

          default: admin_api_key_actor

        - `admin_api_key_id: string`

        - `ip_address: string`

        - `user_agent: string`

      - `ServiceAccountActor object`

        - `type: optional "service_account_actor"`

          default: service_account_actor

        - `ip_address: string`

        - `service_account_id: string`

        - `user_agent: string`

      - `ScimDirectorySyncActor object`

        - `type: optional "scim_directory_sync_actor"`

          default: scim_directory_sync_actor

        - `directory_id: string`

        - `workos_event_id: string`

        - `idp_connection_type: optional string or null`

      - `FederatedIdentityActor object`

        A federated external workload authenticated via a verified OIDC token.

        Carries the verified issuer, subject, and audience claims from the
        presented JWT.

        - `type: optional "federated_identity_actor"`

          default: federated_identity_actor

        - `issuer: string`

        - `subject: string`

        - `audience: optional array of string`

        - `ip_address: optional string or null`

        - `user_agent: optional string or null`

      - `FederatedActor object`

        An external identity asserted by a trusted provider — a cloud-provider
        gateway or a customer-registered federation issuer — acting without an
        Anthropic-provisioned account or service account.

        - `type: optional "federated_actor"`

          default: federated_actor

        - `provider: Aws or Azure or Gcp or Oidc`

          - `Aws object`

            Asserting party: the AWS account the organization is bound to.

            - `type: optional "aws"`

              default: aws

            - `account_id: string`

            - `signed_principal: string`

              The AWS-signed ARN of the IAM principal that requested the token.

          - `Azure object`

            Asserting party: the Azure subscription the organization is bound to.

            - `type: optional "azure"`

              default: azure

            - `subscription_id: string`

          - `Gcp object`

            Asserting party: the GCP project the organization is bound to.

            - `type: optional "gcp"`

              default: gcp

            - `project_number: string`

          - `Oidc object`

            Asserting party: a customer-registered OIDC federation issuer.

            - `type: optional "oidc"`

              default: oidc

            - `issuer: optional string or null`

              The federation issuer's URL. Null when the presented credential failed verification.

        - `ip_address: optional string or null`

        - `subject: optional string or null`

          The provider's verified identifier for the caller; its form depends on the provider.

        - `user_agent: optional string or null`

      - `AttestedDeviceActor object`

        An attested mobile device authenticated via Apple App Attest.

        - `type: optional "attested_device_actor"`

          default: attested_device_actor

        - `external_client_id: string`

        - `kid_hash: string`

        - `ip_address: optional string or null`

        - `user_agent: optional string or null`

    - `step: string`

      The checklist step that was delegated, for example `enable_sso` or `verify_domain`.

    - `id: optional string`

      Unique identifier for the activity e.g. 'activity_abcd1234'

    - `created_at: optional string`

      When this activity occurred.

      format: date-time

    - `delegate_email: optional string or null`

      Email address the step was delegated to; present only when the delegate is not yet an organization member.

    - `delegate_user_id: optional string or null`

      Tagged ID of the organization member the step was delegated to; absent when the step was delegated to an email address that has not joined the organization.

    - `organization_id: optional string or null`

      Organization ID this activity is associated with

    - `organization_uuid: optional string or null`

      Organization UUID where the activity occurred. Null when the activity is not tied to an organization (for example, login and logout events or calls to the Compliance API).

  - `AdminSetupChecklistStepDelegationCancelled object`

    The delegation of a Claude Enterprise admin setup checklist step was cancelled.

    - `type: optional "admin_setup_checklist_step_delegation_cancelled"`

      default: admin_setup_checklist_step_delegation_cancelled

    - `actor: APIActor or UserActor or UnauthenticatedUserActor or 9 more`

      - `APIActor object`

        - `type: optional "api_actor"`

          default: api_actor

        - `api_key_id: string`

        - `ip_address: string`

        - `user_agent: string`

      - `UserActor object`

        - `type: optional "user_actor"`

          default: user_actor

        - `email_address: string`

          format: email

        - `ip_address: string`

        - `user_agent: string`

        - `user_id: string`

      - `UnauthenticatedUserActor object`

        - `type: optional "unauthenticated_user_actor"`

          default: unauthenticated_user_actor

        - `ip_address: string`

        - `user_agent: string`

        - `unauthenticated_email_address: optional string or null`

          format: email

      - `AnthropicActor object`

        - `type: optional "anthropic_actor"`

          default: anthropic_actor

        - `email_address: optional string or null`

          format: email

      - `SystemActor object`

        Automated background processing performed by Anthropic systems, acting
        without a user or customer credential.

        - `type: optional "system_actor"`

          default: system_actor

        - `service: optional string or null`

          Name of the automated process that performed the action, when known.

      - `AgentActor object`

        An agent acting under its own identity rather than a user's.

        - `type: optional "agent_actor"`

          default: agent_actor

        - `agent_id: string`

          The agent's ID, such as "cagt_01HX...".

      - `AdminAPIKeyActor object`

        - `type: optional "admin_api_key_actor"`

          default: admin_api_key_actor

        - `admin_api_key_id: string`

        - `ip_address: string`

        - `user_agent: string`

      - `ServiceAccountActor object`

        - `type: optional "service_account_actor"`

          default: service_account_actor

        - `ip_address: string`

        - `service_account_id: string`

        - `user_agent: string`

      - `ScimDirectorySyncActor object`

        - `type: optional "scim_directory_sync_actor"`

          default: scim_directory_sync_actor

        - `directory_id: string`

        - `workos_event_id: string`

        - `idp_connection_type: optional string or null`

      - `FederatedIdentityActor object`

        A federated external workload authenticated via a verified OIDC token.

        Carries the verified issuer, subject, and audience claims from the
        presented JWT.

        - `type: optional "federated_identity_actor"`

          default: federated_identity_actor

        - `issuer: string`

        - `subject: string`

        - `audience: optional array of string`

        - `ip_address: optional string or null`

        - `user_agent: optional string or null`

      - `FederatedActor object`

        An external identity asserted by a trusted provider — a cloud-provider
        gateway or a customer-registered federation issuer — acting without an
        Anthropic-provisioned account or service account.

        - `type: optional "federated_actor"`

          default: federated_actor

        - `provider: Aws or Azure or Gcp or Oidc`

          - `Aws object`

            Asserting party: the AWS account the organization is bound to.

            - `type: optional "aws"`

              default: aws

            - `account_id: string`

            - `signed_principal: string`

              The AWS-signed ARN of the IAM principal that requested the token.

          - `Azure object`

            Asserting party: the Azure subscription the organization is bound to.

            - `type: optional "azure"`

              default: azure

            - `subscription_id: string`

          - `Gcp object`

            Asserting party: the GCP project the organization is bound to.

            - `type: optional "gcp"`

              default: gcp

            - `project_number: string`

          - `Oidc object`

            Asserting party: a customer-registered OIDC federation issuer.

            - `type: optional "oidc"`

              default: oidc

            - `issuer: optional string or null`

              The federation issuer's URL. Null when the presented credential failed verification.

        - `ip_address: optional string or null`

        - `subject: optional string or null`

          The provider's verified identifier for the caller; its form depends on the provider.

        - `user_agent: optional string or null`

      - `AttestedDeviceActor object`

        An attested mobile device authenticated via Apple App Attest.

        - `type: optional "attested_device_actor"`

          default: attested_device_actor

        - `external_client_id: string`

        - `kid_hash: string`

        - `ip_address: optional string or null`

        - `user_agent: optional string or null`

    - `step: string`

      The checklist step whose delegation was cancelled.

    - `id: optional string`

      Unique identifier for the activity e.g. 'activity_abcd1234'

    - `created_at: optional string`

      When this activity occurred.

      format: date-time

    - `organization_id: optional string or null`

      Organization ID this activity is associated with

    - `organization_uuid: optional string or null`

      Organization UUID where the activity occurred. Null when the activity is not tied to an organization (for example, login and logout events or calls to the Compliance API).

  - `AgeVerified object`

    User age was verified.

    This activity type is retired: this feed no longer records age
    verifications. Activities of this type recorded earlier are still returned.

    - `type: optional "age_verified"`

      default: age_verified

    - `actor: APIActor or UserActor or UnauthenticatedUserActor or 9 more`

      - `APIActor object`

        - `type: optional "api_actor"`

          default: api_actor

        - `api_key_id: string`

        - `ip_address: string`

        - `user_agent: string`

      - `UserActor object`

        - `type: optional "user_actor"`

          default: user_actor

        - `email_address: string`

          format: email

        - `ip_address: string`

        - `user_agent: string`

        - `user_id: string`

      - `UnauthenticatedUserActor object`

        - `type: optional "unauthenticated_user_actor"`

          default: unauthenticated_user_actor

        - `ip_address: string`

        - `user_agent: string`

        - `unauthenticated_email_address: optional string or null`

          format: email

      - `AnthropicActor object`

        - `type: optional "anthropic_actor"`

          default: anthropic_actor

        - `email_address: optional string or null`

          format: email

      - `SystemActor object`

        Automated background processing performed by Anthropic systems, acting
        without a user or customer credential.

        - `type: optional "system_actor"`

          default: system_actor

        - `service: optional string or null`

          Name of the automated process that performed the action, when known.

      - `AgentActor object`

        An agent acting under its own identity rather than a user's.

        - `type: optional "agent_actor"`

          default: agent_actor

        - `agent_id: string`

          The agent's ID, such as "cagt_01HX...".

      - `AdminAPIKeyActor object`

        - `type: optional "admin_api_key_actor"`

          default: admin_api_key_actor

        - `admin_api_key_id: string`

        - `ip_address: string`

        - `user_agent: string`

      - `ServiceAccountActor object`

        - `type: optional "service_account_actor"`

          default: service_account_actor

        - `ip_address: string`

        - `service_account_id: string`

        - `user_agent: string`

      - `ScimDirectorySyncActor object`

        - `type: optional "scim_directory_sync_actor"`

          default: scim_directory_sync_actor

        - `directory_id: string`

        - `workos_event_id: string`

        - `idp_connection_type: optional string or null`

      - `FederatedIdentityActor object`

        A federated external workload authenticated via a verified OIDC token.

        Carries the verified issuer, subject, and audience claims from the
        presented JWT.

        - `type: optional "federated_identity_actor"`

          default: federated_identity_actor

        - `issuer: string`

        - `subject: string`

        - `audience: optional array of string`

        - `ip_address: optional string or null`

        - `user_agent: optional string or null`

      - `FederatedActor object`

        An external identity asserted by a trusted provider — a cloud-provider
        gateway or a customer-registered federation issuer — acting without an
        Anthropic-provisioned account or service account.

        - `type: optional "federated_actor"`

          default: federated_actor

        - `provider: Aws or Azure or Gcp or Oidc`

          - `Aws object`

            Asserting party: the AWS account the organization is bound to.

            - `type: optional "aws"`

              default: aws

            - `account_id: string`

            - `signed_principal: string`

              The AWS-signed ARN of the IAM principal that requested the token.

          - `Azure object`

            Asserting party: the Azure subscription the organization is bound to.

            - `type: optional "azure"`

              default: azure

            - `subscription_id: string`

          - `Gcp object`

            Asserting party: the GCP project the organization is bound to.

            - `type: optional "gcp"`

              default: gcp

            - `project_number: string`

          - `Oidc object`

            Asserting party: a customer-registered OIDC federation issuer.

            - `type: optional "oidc"`

              default: oidc

            - `issuer: optional string or null`

              The federation issuer's URL. Null when the presented credential failed verification.

        - `ip_address: optional string or null`

        - `subject: optional string or null`

          The provider's verified identifier for the caller; its form depends on the provider.

        - `user_agent: optional string or null`

      - `AttestedDeviceActor object`

        An attested mobile device authenticated via Apple App Attest.

        - `type: optional "attested_device_actor"`

          default: attested_device_actor

        - `external_client_id: string`

        - `kid_hash: string`

        - `ip_address: optional string or null`

        - `user_agent: optional string or null`

    - `id: optional string`

      Unique identifier for the activity e.g. 'activity_abcd1234'

    - `created_at: optional string`

      When this activity occurred.

      format: date-time

    - `organization_id: optional string or null`

      Organization ID this activity is associated with

    - `organization_uuid: optional string or null`

      Organization UUID where the activity occurred. Null when the activity is not tied to an organization (for example, login and logout events or calls to the Compliance API).

  - `AnonymousMobileLoginAttempted object`

    Anonymous mobile login was attempted.

    - `type: optional "anonymous_mobile_login_attempted"`

      default: anonymous_mobile_login_attempted

    - `actor: APIActor or UserActor or UnauthenticatedUserActor or 9 more`

      - `APIActor object`

        - `type: optional "api_actor"`

          default: api_actor

        - `api_key_id: string`

        - `ip_address: string`

        - `user_agent: string`

      - `UserActor object`

        - `type: optional "user_actor"`

          default: user_actor

        - `email_address: string`

          format: email

        - `ip_address: string`

        - `user_agent: string`

        - `user_id: string`

      - `UnauthenticatedUserActor object`

        - `type: optional "unauthenticated_user_actor"`

          default: unauthenticated_user_actor

        - `ip_address: string`

        - `user_agent: string`

        - `unauthenticated_email_address: optional string or null`

          format: email

      - `AnthropicActor object`

        - `type: optional "anthropic_actor"`

          default: anthropic_actor

        - `email_address: optional string or null`

          format: email

      - `SystemActor object`

        Automated background processing performed by Anthropic systems, acting
        without a user or customer credential.

        - `type: optional "system_actor"`

          default: system_actor

        - `service: optional string or null`

          Name of the automated process that performed the action, when known.

      - `AgentActor object`

        An agent acting under its own identity rather than a user's.

        - `type: optional "agent_actor"`

          default: agent_actor

        - `agent_id: string`

          The agent's ID, such as "cagt_01HX...".

      - `AdminAPIKeyActor object`

        - `type: optional "admin_api_key_actor"`

          default: admin_api_key_actor

        - `admin_api_key_id: string`

        - `ip_address: string`

        - `user_agent: string`

      - `ServiceAccountActor object`

        - `type: optional "service_account_actor"`

          default: service_account_actor

        - `ip_address: string`

        - `service_account_id: string`

        - `user_agent: string`

      - `ScimDirectorySyncActor object`

        - `type: optional "scim_directory_sync_actor"`

          default: scim_directory_sync_actor

        - `directory_id: string`

        - `workos_event_id: string`

        - `idp_connection_type: optional string or null`

      - `FederatedIdentityActor object`

        A federated external workload authenticated via a verified OIDC token.

        Carries the verified issuer, subject, and audience claims from the
        presented JWT.

        - `type: optional "federated_identity_actor"`

          default: federated_identity_actor

        - `issuer: string`

        - `subject: string`

        - `audience: optional array of string`

        - `ip_address: optional string or null`

        - `user_agent: optional string or null`

      - `FederatedActor object`

        An external identity asserted by a trusted provider — a cloud-provider
        gateway or a customer-registered federation issuer — acting without an
        Anthropic-provisioned account or service account.

        - `type: optional "federated_actor"`

          default: federated_actor

        - `provider: Aws or Azure or Gcp or Oidc`

          - `Aws object`

            Asserting party: the AWS account the organization is bound to.

            - `type: optional "aws"`

              default: aws

            - `account_id: string`

            - `signed_principal: string`

              The AWS-signed ARN of the IAM principal that requested the token.

          - `Azure object`

            Asserting party: the Azure subscription the organization is bound to.

            - `type: optional "azure"`

              default: azure

            - `subscription_id: string`

          - `Gcp object`

            Asserting party: the GCP project the organization is bound to.

            - `type: optional "gcp"`

              default: gcp

            - `project_number: string`

          - `Oidc object`

            Asserting party: a customer-registered OIDC federation issuer.

            - `type: optional "oidc"`

              default: oidc

            - `issuer: optional string or null`

              The federation issuer's URL. Null when the presented credential failed verification.

        - `ip_address: optional string or null`

        - `subject: optional string or null`

          The provider's verified identifier for the caller; its form depends on the provider.

        - `user_agent: optional string or null`

      - `AttestedDeviceActor object`

        An attested mobile device authenticated via Apple App Attest.

        - `type: optional "attested_device_actor"`

          default: attested_device_actor

        - `external_client_id: string`

        - `kid_hash: string`

        - `ip_address: optional string or null`

        - `user_agent: optional string or null`

    - `id: optional string`

      Unique identifier for the activity e.g. 'activity_abcd1234'

    - `created_at: optional string`

      When this activity occurred.

      format: date-time

    - `organization_id: optional string or null`

      Organization ID this activity is associated with

    - `organization_uuid: optional string or null`

      Organization UUID where the activity occurred. Null when the activity is not tied to an organization (for example, login and logout events or calls to the Compliance API).

  - `AnthropicAccess object`

    An Anthropic employee accessed customer data under a permitted access reason.

    - `type: optional "anthropic_access"`

      default: anthropic_access

    - `actor: APIActor or UserActor or UnauthenticatedUserActor or 9 more`

      - `APIActor object`

        - `type: optional "api_actor"`

          default: api_actor

        - `api_key_id: string`

        - `ip_address: string`

        - `user_agent: string`

      - `UserActor object`

        - `type: optional "user_actor"`

          default: user_actor

        - `email_address: string`

          format: email

        - `ip_address: string`

        - `user_agent: string`

        - `user_id: string`

      - `UnauthenticatedUserActor object`

        - `type: optional "unauthenticated_user_actor"`

          default: unauthenticated_user_actor

        - `ip_address: string`

        - `user_agent: string`

        - `unauthenticated_email_address: optional string or null`

          format: email

      - `AnthropicActor object`

        - `type: optional "anthropic_actor"`

          default: anthropic_actor

        - `email_address: optional string or null`

          format: email

      - `SystemActor object`

        Automated background processing performed by Anthropic systems, acting
        without a user or customer credential.

        - `type: optional "system_actor"`

          default: system_actor

        - `service: optional string or null`

          Name of the automated process that performed the action, when known.

      - `AgentActor object`

        An agent acting under its own identity rather than a user's.

        - `type: optional "agent_actor"`

          default: agent_actor

        - `agent_id: string`

          The agent's ID, such as "cagt_01HX...".

      - `AdminAPIKeyActor object`

        - `type: optional "admin_api_key_actor"`

          default: admin_api_key_actor

        - `admin_api_key_id: string`

        - `ip_address: string`

        - `user_agent: string`

      - `ServiceAccountActor object`

        - `type: optional "service_account_actor"`

          default: service_account_actor

        - `ip_address: string`

        - `service_account_id: string`

        - `user_agent: string`

      - `ScimDirectorySyncActor object`

        - `type: optional "scim_directory_sync_actor"`

          default: scim_directory_sync_actor

        - `directory_id: string`

        - `workos_event_id: string`

        - `idp_connection_type: optional string or null`

      - `FederatedIdentityActor object`

        A federated external workload authenticated via a verified OIDC token.

        Carries the verified issuer, subject, and audience claims from the
        presented JWT.

        - `type: optional "federated_identity_actor"`

          default: federated_identity_actor

        - `issuer: string`

        - `subject: string`

        - `audience: optional array of string`

        - `ip_address: optional string or null`

        - `user_agent: optional string or null`

      - `FederatedActor object`

        An external identity asserted by a trusted provider — a cloud-provider
        gateway or a customer-registered federation issuer — acting without an
        Anthropic-provisioned account or service account.

        - `type: optional "federated_actor"`

          default: federated_actor

        - `provider: Aws or Azure or Gcp or Oidc`

          - `Aws object`

            Asserting party: the AWS account the organization is bound to.

            - `type: optional "aws"`

              default: aws

            - `account_id: string`

            - `signed_principal: string`

              The AWS-signed ARN of the IAM principal that requested the token.

          - `Azure object`

            Asserting party: the Azure subscription the organization is bound to.

            - `type: optional "azure"`

              default: azure

            - `subscription_id: string`

          - `Gcp object`

            Asserting party: the GCP project the organization is bound to.

            - `type: optional "gcp"`

              default: gcp

            - `project_number: string`

          - `Oidc object`

            Asserting party: a customer-registered OIDC federation issuer.

            - `type: optional "oidc"`

              default: oidc

            - `issuer: optional string or null`

              The federation issuer's URL. Null when the presented credential failed verification.

        - `ip_address: optional string or null`

        - `subject: optional string or null`

          The provider's verified identifier for the caller; its form depends on the provider.

        - `user_agent: optional string or null`

      - `AttestedDeviceActor object`

        An attested mobile device authenticated via Apple App Attest.

        - `type: optional "attested_device_actor"`

          default: attested_device_actor

        - `external_client_id: string`

        - `kid_hash: string`

        - `ip_address: optional string or null`

        - `user_agent: optional string or null`

    - `reason_code: "incident_response" or "safety_review" or "unspecified"`

      The permitted access reason under which the data was accessed.

      - `"incident_response"`

      - `"safety_review"`

      - `"unspecified"`

    - `id: optional string`

      Unique identifier for the activity e.g. 'activity_abcd1234'

    - `accessed_at: optional string or null`

      When the data was accessed.

      format: date-time

    - `accessor_department: optional string or null`

      The team or department of the Anthropic employee who accessed the data.

    - `created_at: optional string`

      When this activity occurred.

      format: date-time

    - `organization_id: optional string or null`

      Organization ID this activity is associated with

    - `organization_uuid: optional string or null`

      Organization UUID where the activity occurred. Null when the activity is not tied to an organization (for example, login and logout events or calls to the Compliance API).

    - `resource_details: optional object or null`

      The resource that was accessed. Some records do not name one.

      - `type: string`

        The kind of resource, for example "message" (a Messages API request). More kinds will be added, so clients should accept any value.

      - `id: string`

        The resource's identifier as the organization knows it, e.g. the tagged ID "msg_01HX...".

    - `transparency_log_leaf_index: optional number or null`

      The transparency log's org-scoped leaf index for this activity, when it was ingested through the tamper-evident log. An UNVERIFIED lookup hint: presence is never evidence of log inclusion — verify via the log's inclusion proof before treating the activity as tamper-logged. Absent for activities recorded before transparency-log coverage or outside it.

    - `user_profile_id: optional string or null`

      Tagged ID of the user profile the accessed data was created under, e.g. "uprof_01HX...". Present only when the data was created under a user profile.

    - `workspace_id: optional string or null`

      Tagged workspace ID, e.g. "wrkspc_01HX...". Not set when the data is not attributed to a workspace.

    - `workspace_uuid: optional string or null`

      **Deprecated**

      The workspace's ID as a UUID. Deprecated: use workspace_id instead.

  - `APIKeyCreated object`

    Activity logged when a new API key is created.

    - `type: optional "api_key_created"`

      default: api_key_created

    - `actor: APIActor or UserActor or UnauthenticatedUserActor or 9 more`

      - `APIActor object`

        - `type: optional "api_actor"`

          default: api_actor

        - `api_key_id: string`

        - `ip_address: string`

        - `user_agent: string`

      - `UserActor object`

        - `type: optional "user_actor"`

          default: user_actor

        - `email_address: string`

          format: email

        - `ip_address: string`

        - `user_agent: string`

        - `user_id: string`

      - `UnauthenticatedUserActor object`

        - `type: optional "unauthenticated_user_actor"`

          default: unauthenticated_user_actor

        - `ip_address: string`

        - `user_agent: string`

        - `unauthenticated_email_address: optional string or null`

          format: email

      - `AnthropicActor object`

        - `type: optional "anthropic_actor"`

          default: anthropic_actor

        - `email_address: optional string or null`

          format: email

      - `SystemActor object`

        Automated background processing performed by Anthropic systems, acting
        without a user or customer credential.

        - `type: optional "system_actor"`

          default: system_actor

        - `service: optional string or null`

          Name of the automated process that performed the action, when known.

      - `AgentActor object`

        An agent acting under its own identity rather than a user's.

        - `type: optional "agent_actor"`

          default: agent_actor

        - `agent_id: string`

          The agent's ID, such as "cagt_01HX...".

      - `AdminAPIKeyActor object`

        - `type: optional "admin_api_key_actor"`

          default: admin_api_key_actor

        - `admin_api_key_id: string`

        - `ip_address: string`

        - `user_agent: string`

      - `ServiceAccountActor object`

        - `type: optional "service_account_actor"`

          default: service_account_actor

        - `ip_address: string`

        - `service_account_id: string`

        - `user_agent: string`

      - `ScimDirectorySyncActor object`

        - `type: optional "scim_directory_sync_actor"`

          default: scim_directory_sync_actor

        - `directory_id: string`

        - `workos_event_id: string`

        - `idp_connection_type: optional string or null`

      - `FederatedIdentityActor object`

        A federated external workload authenticated via a verified OIDC token.

        Carries the verified issuer, subject, and audience claims from the
        presented JWT.

        - `type: optional "federated_identity_actor"`

          default: federated_identity_actor

        - `issuer: string`

        - `subject: string`

        - `audience: optional array of string`

        - `ip_address: optional string or null`

        - `user_agent: optional string or null`

      - `FederatedActor object`

        An external identity asserted by a trusted provider — a cloud-provider
        gateway or a customer-registered federation issuer — acting without an
        Anthropic-provisioned account or service account.

        - `type: optional "federated_actor"`

          default: federated_actor

        - `provider: Aws or Azure or Gcp or Oidc`

          - `Aws object`

            Asserting party: the AWS account the organization is bound to.

            - `type: optional "aws"`

              default: aws

            - `account_id: string`

            - `signed_principal: string`

              The AWS-signed ARN of the IAM principal that requested the token.

          - `Azure object`

            Asserting party: the Azure subscription the organization is bound to.

            - `type: optional "azure"`

              default: azure

            - `subscription_id: string`

          - `Gcp object`

            Asserting party: the GCP project the organization is bound to.

            - `type: optional "gcp"`

              default: gcp

            - `project_number: string`

          - `Oidc object`

            Asserting party: a customer-registered OIDC federation issuer.

            - `type: optional "oidc"`

              default: oidc

            - `issuer: optional string or null`

              The federation issuer's URL. Null when the presented credential failed verification.

        - `ip_address: optional string or null`

        - `subject: optional string or null`

          The provider's verified identifier for the caller; its form depends on the provider.

        - `user_agent: optional string or null`

      - `AttestedDeviceActor object`

        An attested mobile device authenticated via Apple App Attest.

        - `type: optional "attested_device_actor"`

          default: attested_device_actor

        - `external_client_id: string`

        - `kid_hash: string`

        - `ip_address: optional string or null`

        - `user_agent: optional string or null`

    - `api_key_id: string`

      The tagged ID of the created API key

    - `id: optional string`

      Unique identifier for the activity e.g. 'activity_abcd1234'

    - `created_at: optional string`

      When this activity occurred.

      format: date-time

    - `organization_id: optional string or null`

      Organization ID this activity is associated with

    - `organization_uuid: optional string or null`

      Organization UUID where the activity occurred. Null when the activity is not tied to an organization (for example, login and logout events or calls to the Compliance API).

    - `restricted_to_organization: optional boolean or null`

      Whether the key was restricted to the creating organization, rather than granted access across the whole parent organization

    - `scopes: optional array of string`

      The scopes for this API key

  - `AppleWatchLoginSucceeded object`

    A user's Apple Watch was signed in to Claude through the Claude app on their iPhone.

    - `type: optional "apple_watch_login_succeeded"`

      default: apple_watch_login_succeeded

    - `actor: APIActor or UserActor or UnauthenticatedUserActor or 9 more`

      - `APIActor object`

        - `type: optional "api_actor"`

          default: api_actor

        - `api_key_id: string`

        - `ip_address: string`

        - `user_agent: string`

      - `UserActor object`

        - `type: optional "user_actor"`

          default: user_actor

        - `email_address: string`

          format: email

        - `ip_address: string`

        - `user_agent: string`

        - `user_id: string`

      - `UnauthenticatedUserActor object`

        - `type: optional "unauthenticated_user_actor"`

          default: unauthenticated_user_actor

        - `ip_address: string`

        - `user_agent: string`

        - `unauthenticated_email_address: optional string or null`

          format: email

      - `AnthropicActor object`

        - `type: optional "anthropic_actor"`

          default: anthropic_actor

        - `email_address: optional string or null`

          format: email

      - `SystemActor object`

        Automated background processing performed by Anthropic systems, acting
        without a user or customer credential.

        - `type: optional "system_actor"`

          default: system_actor

        - `service: optional string or null`

          Name of the automated process that performed the action, when known.

      - `AgentActor object`

        An agent acting under its own identity rather than a user's.

        - `type: optional "agent_actor"`

          default: agent_actor

        - `agent_id: string`

          The agent's ID, such as "cagt_01HX...".

      - `AdminAPIKeyActor object`

        - `type: optional "admin_api_key_actor"`

          default: admin_api_key_actor

        - `admin_api_key_id: string`

        - `ip_address: string`

        - `user_agent: string`

      - `ServiceAccountActor object`

        - `type: optional "service_account_actor"`

          default: service_account_actor

        - `ip_address: string`

        - `service_account_id: string`

        - `user_agent: string`

      - `ScimDirectorySyncActor object`

        - `type: optional "scim_directory_sync_actor"`

          default: scim_directory_sync_actor

        - `directory_id: string`

        - `workos_event_id: string`

        - `idp_connection_type: optional string or null`

      - `FederatedIdentityActor object`

        A federated external workload authenticated via a verified OIDC token.

        Carries the verified issuer, subject, and audience claims from the
        presented JWT.

        - `type: optional "federated_identity_actor"`

          default: federated_identity_actor

        - `issuer: string`

        - `subject: string`

        - `audience: optional array of string`

        - `ip_address: optional string or null`

        - `user_agent: optional string or null`

      - `FederatedActor object`

        An external identity asserted by a trusted provider — a cloud-provider
        gateway or a customer-registered federation issuer — acting without an
        Anthropic-provisioned account or service account.

        - `type: optional "federated_actor"`

          default: federated_actor

        - `provider: Aws or Azure or Gcp or Oidc`

          - `Aws object`

            Asserting party: the AWS account the organization is bound to.

            - `type: optional "aws"`

              default: aws

            - `account_id: string`

            - `signed_principal: string`

              The AWS-signed ARN of the IAM principal that requested the token.

          - `Azure object`

            Asserting party: the Azure subscription the organization is bound to.

            - `type: optional "azure"`

              default: azure

            - `subscription_id: string`

          - `Gcp object`

            Asserting party: the GCP project the organization is bound to.

            - `type: optional "gcp"`

              default: gcp

            - `project_number: string`

          - `Oidc object`

            Asserting party: a customer-registered OIDC federation issuer.

            - `type: optional "oidc"`

              default: oidc

            - `issuer: optional string or null`

              The federation issuer's URL. Null when the presented credential failed verification.

        - `ip_address: optional string or null`

        - `subject: optional string or null`

          The provider's verified identifier for the caller; its form depends on the provider.

        - `user_agent: optional string or null`

      - `AttestedDeviceActor object`

        An attested mobile device authenticated via Apple App Attest.

        - `type: optional "attested_device_actor"`

          default: attested_device_actor

        - `external_client_id: string`

        - `kid_hash: string`

        - `ip_address: optional string or null`

        - `user_agent: optional string or null`

    - `id: optional string`

      Unique identifier for the activity e.g. 'activity_abcd1234'

    - `created_at: optional string`

      When this activity occurred.

      format: date-time

    - `organization_id: optional string or null`

      Organization ID this activity is associated with

    - `organization_uuid: optional string or null`

      Organization UUID where the activity occurred. Null when the activity is not tied to an organization (for example, login and logout events or calls to the Compliance API).

  - `ClaudeArtifactAccessFailed object`

    An attempt to access an artifact failed.

    - `type: optional "claude_artifact_access_failed"`

      default: claude_artifact_access_failed

    - `actor: APIActor or UserActor or UnauthenticatedUserActor or 9 more`

      - `APIActor object`

        - `type: optional "api_actor"`

          default: api_actor

        - `api_key_id: string`

        - `ip_address: string`

        - `user_agent: string`

      - `UserActor object`

        - `type: optional "user_actor"`

          default: user_actor

        - `email_address: string`

          format: email

        - `ip_address: string`

        - `user_agent: string`

        - `user_id: string`

      - `UnauthenticatedUserActor object`

        - `type: optional "unauthenticated_user_actor"`

          default: unauthenticated_user_actor

        - `ip_address: string`

        - `user_agent: string`

        - `unauthenticated_email_address: optional string or null`

          format: email

      - `AnthropicActor object`

        - `type: optional "anthropic_actor"`

          default: anthropic_actor

        - `email_address: optional string or null`

          format: email

      - `SystemActor object`

        Automated background processing performed by Anthropic systems, acting
        without a user or customer credential.

        - `type: optional "system_actor"`

          default: system_actor

        - `service: optional string or null`

          Name of the automated process that performed the action, when known.

      - `AgentActor object`

        An agent acting under its own identity rather than a user's.

        - `type: optional "agent_actor"`

          default: agent_actor

        - `agent_id: string`

          The agent's ID, such as "cagt_01HX...".

      - `AdminAPIKeyActor object`

        - `type: optional "admin_api_key_actor"`

          default: admin_api_key_actor

        - `admin_api_key_id: string`

        - `ip_address: string`

        - `user_agent: string`

      - `ServiceAccountActor object`

        - `type: optional "service_account_actor"`

          default: service_account_actor

        - `ip_address: string`

        - `service_account_id: string`

        - `user_agent: string`

      - `ScimDirectorySyncActor object`

        - `type: optional "scim_directory_sync_actor"`

          default: scim_directory_sync_actor

        - `directory_id: string`

        - `workos_event_id: string`

        - `idp_connection_type: optional string or null`

      - `FederatedIdentityActor object`

        A federated external workload authenticated via a verified OIDC token.

        Carries the verified issuer, subject, and audience claims from the
        presented JWT.

        - `type: optional "federated_identity_actor"`

          default: federated_identity_actor

        - `issuer: string`

        - `subject: string`

        - `audience: optional array of string`

        - `ip_address: optional string or null`

        - `user_agent: optional string or null`

      - `FederatedActor object`

        An external identity asserted by a trusted provider — a cloud-provider
        gateway or a customer-registered federation issuer — acting without an
        Anthropic-provisioned account or service account.

        - `type: optional "federated_actor"`

          default: federated_actor

        - `provider: Aws or Azure or Gcp or Oidc`

          - `Aws object`

            Asserting party: the AWS account the organization is bound to.

            - `type: optional "aws"`

              default: aws

            - `account_id: string`

            - `signed_principal: string`

              The AWS-signed ARN of the IAM principal that requested the token.

          - `Azure object`

            Asserting party: the Azure subscription the organization is bound to.

            - `type: optional "azure"`

              default: azure

            - `subscription_id: string`

          - `Gcp object`

            Asserting party: the GCP project the organization is bound to.

            - `type: optional "gcp"`

              default: gcp

            - `project_number: string`

          - `Oidc object`

            Asserting party: a customer-registered OIDC federation issuer.

            - `type: optional "oidc"`

              default: oidc

            - `issuer: optional string or null`

              The federation issuer's URL. Null when the presented credential failed verification.

        - `ip_address: optional string or null`

        - `subject: optional string or null`

          The provider's verified identifier for the caller; its form depends on the provider.

        - `user_agent: optional string or null`

      - `AttestedDeviceActor object`

        An attested mobile device authenticated via Apple App Attest.

        - `type: optional "attested_device_actor"`

          default: attested_device_actor

        - `external_client_id: string`

        - `kid_hash: string`

        - `ip_address: optional string or null`

        - `user_agent: optional string or null`

    - `id: optional string`

      Unique identifier for the activity e.g. 'activity_abcd1234'

    - `claude_artifact_id: optional string or null`

      The artifact's identifier, when known.

    - `claude_artifact_version_id: optional string or null`

      The version of the artifact the user attempted to access, when known.

    - `created_at: optional string`

      When this activity occurred.

      format: date-time

    - `organization_id: optional string or null`

      Organization ID this activity is associated with

    - `organization_uuid: optional string or null`

      Organization UUID where the activity occurred. Null when the activity is not tied to an organization (for example, login and logout events or calls to the Compliance API).

    - `reason: optional string or null`

      The reason access was denied, when recorded.

  - `ClaudeArtifactCommented object`

    Comment activity on a published artifact: a comment was added, a thread's resolved state was changed, or a thread was deleted. The actor is the user who performed the action; the comment text itself is stored with the artifact and is not part of this record.

    - `type: optional "claude_artifact_commented"`

      default: claude_artifact_commented

    - `actor: APIActor or UserActor or UnauthenticatedUserActor or 9 more`

      - `APIActor object`

        - `type: optional "api_actor"`

          default: api_actor

        - `api_key_id: string`

        - `ip_address: string`

        - `user_agent: string`

      - `UserActor object`

        - `type: optional "user_actor"`

          default: user_actor

        - `email_address: string`

          format: email

        - `ip_address: string`

        - `user_agent: string`

        - `user_id: string`

      - `UnauthenticatedUserActor object`

        - `type: optional "unauthenticated_user_actor"`

          default: unauthenticated_user_actor

        - `ip_address: string`

        - `user_agent: string`

        - `unauthenticated_email_address: optional string or null`

          format: email

      - `AnthropicActor object`

        - `type: optional "anthropic_actor"`

          default: anthropic_actor

        - `email_address: optional string or null`

          format: email

      - `SystemActor object`

        Automated background processing performed by Anthropic systems, acting
        without a user or customer credential.

        - `type: optional "system_actor"`

          default: system_actor

        - `service: optional string or null`

          Name of the automated process that performed the action, when known.

      - `AgentActor object`

        An agent acting under its own identity rather than a user's.

        - `type: optional "agent_actor"`

          default: agent_actor

        - `agent_id: string`

          The agent's ID, such as "cagt_01HX...".

      - `AdminAPIKeyActor object`

        - `type: optional "admin_api_key_actor"`

          default: admin_api_key_actor

        - `admin_api_key_id: string`

        - `ip_address: string`

        - `user_agent: string`

      - `ServiceAccountActor object`

        - `type: optional "service_account_actor"`

          default: service_account_actor

        - `ip_address: string`

        - `service_account_id: string`

        - `user_agent: string`

      - `ScimDirectorySyncActor object`

        - `type: optional "scim_directory_sync_actor"`

          default: scim_directory_sync_actor

        - `directory_id: string`

        - `workos_event_id: string`

        - `idp_connection_type: optional string or null`

      - `FederatedIdentityActor object`

        A federated external workload authenticated via a verified OIDC token.

        Carries the verified issuer, subject, and audience claims from the
        presented JWT.

        - `type: optional "federated_identity_actor"`

          default: federated_identity_actor

        - `issuer: string`

        - `subject: string`

        - `audience: optional array of string`

        - `ip_address: optional string or null`

        - `user_agent: optional string or null`

      - `FederatedActor object`

        An external identity asserted by a trusted provider — a cloud-provider
        gateway or a customer-registered federation issuer — acting without an
        Anthropic-provisioned account or service account.

        - `type: optional "federated_actor"`

          default: federated_actor

        - `provider: Aws or Azure or Gcp or Oidc`

          - `Aws object`

            Asserting party: the AWS account the organization is bound to.

            - `type: optional "aws"`

              default: aws

            - `account_id: string`

            - `signed_principal: string`

              The AWS-signed ARN of the IAM principal that requested the token.

          - `Azure object`

            Asserting party: the Azure subscription the organization is bound to.

            - `type: optional "azure"`

              default: azure

            - `subscription_id: string`

          - `Gcp object`

            Asserting party: the GCP project the organization is bound to.

            - `type: optional "gcp"`

              default: gcp

            - `project_number: string`

          - `Oidc object`

            Asserting party: a customer-registered OIDC federation issuer.

            - `type: optional "oidc"`

              default: oidc

            - `issuer: optional string or null`

              The federation issuer's URL. Null when the presented credential failed verification.

        - `ip_address: optional string or null`

        - `subject: optional string or null`

          The provider's verified identifier for the caller; its form depends on the provider.

        - `user_agent: optional string or null`

      - `AttestedDeviceActor object`

        An attested mobile device authenticated via Apple App Attest.

        - `type: optional "attested_device_actor"`

          default: attested_device_actor

        - `external_client_id: string`

        - `kid_hash: string`

        - `ip_address: optional string or null`

        - `user_agent: optional string or null`

    - `claude_artifact_id: string`

      The artifact's identifier.

    - `comment_action: "activate_thread" or "asked_resolve" or "create_thread" or 12 more`

      The action recorded: for example a new comment thread, a reply to an existing thread, a thread resolved, reopened, or deleted, a thread's Claude activation granted or revoked, a comment's text rewritten by its author, an existing comment sent to Claude or withdrawn from Claude, or a thread resolved by a Claude session.

      - `"activate_thread"`

      - `"asked_resolve"`

      - `"create_thread"`

      - `"deactivate_thread"`

      - `"delete_comment"`

      - `"delete_thread"`

      - `"edit_comment"`

      - `"move_thread"`

      - `"reopen"`

      - `"reply"`

      - `"resolve"`

      - `"send_to_claude"`

      - `"session_resolve"`

      - `"unsend_to_claude"`

      - `"unspecified"`

    - `id: optional string`

      Unique identifier for the activity e.g. 'activity_abcd1234'

    - `actor_outside_organization: optional boolean or null`

      True when the person who acted belongs to a different organization than the artifact's owner organization, such as someone invited by email who accepted commenter or editor access. Absent on older events; treat absence as false.

    - `claude_artifact_comment_id: optional string or null`

      The comment's identifier. Present when the activity relates to a specific comment, for example a new comment, an author's edit of one, or an existing comment sent to Claude or withdrawn from Claude; absent for thread-level actions performed without a comment, such as resolve, reopen, deletion, an activation change, or a resolve by a Claude session.

    - `claude_artifact_comment_thread_id: optional string or null`

      The comment thread's identifier.

    - `claude_artifact_version_id: optional string or null`

      The artifact version the comment activity applied to, when known.

    - `created_at: optional string`

      When this activity occurred.

      format: date-time

    - `organization_id: optional string or null`

      Organization ID this activity is associated with

    - `organization_uuid: optional string or null`

      Organization UUID where the activity occurred. Null when the activity is not tied to an organization (for example, login and logout events or calls to the Compliance API).

  - `ClaudeArtifactCommentsViewed object`

    An artifact's comments were viewed.

    - `type: optional "claude_artifact_comments_viewed"`

      default: claude_artifact_comments_viewed

    - `actor: APIActor or UserActor or UnauthenticatedUserActor or 9 more`

      - `APIActor object`

        - `type: optional "api_actor"`

          default: api_actor

        - `api_key_id: string`

        - `ip_address: string`

        - `user_agent: string`

      - `UserActor object`

        - `type: optional "user_actor"`

          default: user_actor

        - `email_address: string`

          format: email

        - `ip_address: string`

        - `user_agent: string`

        - `user_id: string`

      - `UnauthenticatedUserActor object`

        - `type: optional "unauthenticated_user_actor"`

          default: unauthenticated_user_actor

        - `ip_address: string`

        - `user_agent: string`

        - `unauthenticated_email_address: optional string or null`

          format: email

      - `AnthropicActor object`

        - `type: optional "anthropic_actor"`

          default: anthropic_actor

        - `email_address: optional string or null`

          format: email

      - `SystemActor object`

        Automated background processing performed by Anthropic systems, acting
        without a user or customer credential.

        - `type: optional "system_actor"`

          default: system_actor

        - `service: optional string or null`

          Name of the automated process that performed the action, when known.

      - `AgentActor object`

        An agent acting under its own identity rather than a user's.

        - `type: optional "agent_actor"`

          default: agent_actor

        - `agent_id: string`

          The agent's ID, such as "cagt_01HX...".

      - `AdminAPIKeyActor object`

        - `type: optional "admin_api_key_actor"`

          default: admin_api_key_actor

        - `admin_api_key_id: string`

        - `ip_address: string`

        - `user_agent: string`

      - `ServiceAccountActor object`

        - `type: optional "service_account_actor"`

          default: service_account_actor

        - `ip_address: string`

        - `service_account_id: string`

        - `user_agent: string`

      - `ScimDirectorySyncActor object`

        - `type: optional "scim_directory_sync_actor"`

          default: scim_directory_sync_actor

        - `directory_id: string`

        - `workos_event_id: string`

        - `idp_connection_type: optional string or null`

      - `FederatedIdentityActor object`

        A federated external workload authenticated via a verified OIDC token.

        Carries the verified issuer, subject, and audience claims from the
        presented JWT.

        - `type: optional "federated_identity_actor"`

          default: federated_identity_actor

        - `issuer: string`

        - `subject: string`

        - `audience: optional array of string`

        - `ip_address: optional string or null`

        - `user_agent: optional string or null`

      - `FederatedActor object`

        An external identity asserted by a trusted provider — a cloud-provider
        gateway or a customer-registered federation issuer — acting without an
        Anthropic-provisioned account or service account.

        - `type: optional "federated_actor"`

          default: federated_actor

        - `provider: Aws or Azure or Gcp or Oidc`

          - `Aws object`

            Asserting party: the AWS account the organization is bound to.

            - `type: optional "aws"`

              default: aws

            - `account_id: string`

            - `signed_principal: string`

              The AWS-signed ARN of the IAM principal that requested the token.

          - `Azure object`

            Asserting party: the Azure subscription the organization is bound to.

            - `type: optional "azure"`

              default: azure

            - `subscription_id: string`

          - `Gcp object`

            Asserting party: the GCP project the organization is bound to.

            - `type: optional "gcp"`

              default: gcp

            - `project_number: string`

          - `Oidc object`

            Asserting party: a customer-registered OIDC federation issuer.

            - `type: optional "oidc"`

              default: oidc

            - `issuer: optional string or null`

              The federation issuer's URL. Null when the presented credential failed verification.

        - `ip_address: optional string or null`

        - `subject: optional string or null`

          The provider's verified identifier for the caller; its form depends on the provider.

        - `user_agent: optional string or null`

      - `AttestedDeviceActor object`

        An attested mobile device authenticated via Apple App Attest.

        - `type: optional "attested_device_actor"`

          default: attested_device_actor

        - `external_client_id: string`

        - `kid_hash: string`

        - `ip_address: optional string or null`

        - `user_agent: optional string or null`

    - `claude_artifact_id: string`

      The artifact's identifier.

    - `id: optional string`

      Unique identifier for the activity e.g. 'activity_abcd1234'

    - `claude_artifact_version_id: optional string or null`

      The version of the artifact whose comments were served, when known.

    - `created_at: optional string`

      When this activity occurred.

      format: date-time

    - `organization_id: optional string or null`

      Organization ID this activity is associated with

    - `organization_uuid: optional string or null`

      Organization UUID where the activity occurred. Null when the activity is not tied to an organization (for example, login and logout events or calls to the Compliance API).

  - `ClaudeArtifactCreated object`

    An artifact was created.

    - `type: optional "claude_artifact_created"`

      default: claude_artifact_created

    - `actor: APIActor or UserActor or UnauthenticatedUserActor or 9 more`

      - `APIActor object`

        - `type: optional "api_actor"`

          default: api_actor

        - `api_key_id: string`

        - `ip_address: string`

        - `user_agent: string`

      - `UserActor object`

        - `type: optional "user_actor"`

          default: user_actor

        - `email_address: string`

          format: email

        - `ip_address: string`

        - `user_agent: string`

        - `user_id: string`

      - `UnauthenticatedUserActor object`

        - `type: optional "unauthenticated_user_actor"`

          default: unauthenticated_user_actor

        - `ip_address: string`

        - `user_agent: string`

        - `unauthenticated_email_address: optional string or null`

          format: email

      - `AnthropicActor object`

        - `type: optional "anthropic_actor"`

          default: anthropic_actor

        - `email_address: optional string or null`

          format: email

      - `SystemActor object`

        Automated background processing performed by Anthropic systems, acting
        without a user or customer credential.

        - `type: optional "system_actor"`

          default: system_actor

        - `service: optional string or null`

          Name of the automated process that performed the action, when known.

      - `AgentActor object`

        An agent acting under its own identity rather than a user's.

        - `type: optional "agent_actor"`

          default: agent_actor

        - `agent_id: string`

          The agent's ID, such as "cagt_01HX...".

      - `AdminAPIKeyActor object`

        - `type: optional "admin_api_key_actor"`

          default: admin_api_key_actor

        - `admin_api_key_id: string`

        - `ip_address: string`

        - `user_agent: string`

      - `ServiceAccountActor object`

        - `type: optional "service_account_actor"`

          default: service_account_actor

        - `ip_address: string`

        - `service_account_id: string`

        - `user_agent: string`

      - `ScimDirectorySyncActor object`

        - `type: optional "scim_directory_sync_actor"`

          default: scim_directory_sync_actor

        - `directory_id: string`

        - `workos_event_id: string`

        - `idp_connection_type: optional string or null`

      - `FederatedIdentityActor object`

        A federated external workload authenticated via a verified OIDC token.

        Carries the verified issuer, subject, and audience claims from the
        presented JWT.

        - `type: optional "federated_identity_actor"`

          default: federated_identity_actor

        - `issuer: string`

        - `subject: string`

        - `audience: optional array of string`

        - `ip_address: optional string or null`

        - `user_agent: optional string or null`

      - `FederatedActor object`

        An external identity asserted by a trusted provider — a cloud-provider
        gateway or a customer-registered federation issuer — acting without an
        Anthropic-provisioned account or service account.

        - `type: optional "federated_actor"`

          default: federated_actor

        - `provider: Aws or Azure or Gcp or Oidc`

          - `Aws object`

            Asserting party: the AWS account the organization is bound to.

            - `type: optional "aws"`

              default: aws

            - `account_id: string`

            - `signed_principal: string`

              The AWS-signed ARN of the IAM principal that requested the token.

          - `Azure object`

            Asserting party: the Azure subscription the organization is bound to.

            - `type: optional "azure"`

              default: azure

            - `subscription_id: string`

          - `Gcp object`

            Asserting party: the GCP project the organization is bound to.

            - `type: optional "gcp"`

              default: gcp

            - `project_number: string`

          - `Oidc object`

            Asserting party: a customer-registered OIDC federation issuer.

            - `type: optional "oidc"`

              default: oidc

            - `issuer: optional string or null`

              The federation issuer's URL. Null when the presented credential failed verification.

        - `ip_address: optional string or null`

        - `subject: optional string or null`

          The provider's verified identifier for the caller; its form depends on the provider.

        - `user_agent: optional string or null`

      - `AttestedDeviceActor object`

        An attested mobile device authenticated via Apple App Attest.

        - `type: optional "attested_device_actor"`

          default: attested_device_actor

        - `external_client_id: string`

        - `kid_hash: string`

        - `ip_address: optional string or null`

        - `user_agent: optional string or null`

    - `claude_artifact_id: string`

      Tagged ID of the artifact that was created, e.g. "claude_artifact_01HX...".

    - `id: optional string`

      Unique identifier for the activity e.g. 'activity_abcd1234'

    - `created_at: optional string`

      When this activity occurred.

      format: date-time

    - `organization_id: optional string or null`

      Organization ID this activity is associated with

    - `organization_uuid: optional string or null`

      Organization UUID where the activity occurred. Null when the activity is not tied to an organization (for example, login and logout events or calls to the Compliance API).

  - `ClaudePublishedArtifactDeleted object`

    A published artifact was deleted or unpublished — by its creator, by an organization admin, through the Compliance API, or by Anthropic (for example, when it was removed for a policy violation); one artifact can have more than one of these activities, such as when its deletion is retried.

    - `type: optional "claude_published_artifact_deleted"`

      default: claude_published_artifact_deleted

    - `actor: APIActor or UserActor or UnauthenticatedUserActor or 9 more`

      - `APIActor object`

        - `type: optional "api_actor"`

          default: api_actor

        - `api_key_id: string`

        - `ip_address: string`

        - `user_agent: string`

      - `UserActor object`

        - `type: optional "user_actor"`

          default: user_actor

        - `email_address: string`

          format: email

        - `ip_address: string`

        - `user_agent: string`

        - `user_id: string`

      - `UnauthenticatedUserActor object`

        - `type: optional "unauthenticated_user_actor"`

          default: unauthenticated_user_actor

        - `ip_address: string`

        - `user_agent: string`

        - `unauthenticated_email_address: optional string or null`

          format: email

      - `AnthropicActor object`

        - `type: optional "anthropic_actor"`

          default: anthropic_actor

        - `email_address: optional string or null`

          format: email

      - `SystemActor object`

        Automated background processing performed by Anthropic systems, acting
        without a user or customer credential.

        - `type: optional "system_actor"`

          default: system_actor

        - `service: optional string or null`

          Name of the automated process that performed the action, when known.

      - `AgentActor object`

        An agent acting under its own identity rather than a user's.

        - `type: optional "agent_actor"`

          default: agent_actor

        - `agent_id: string`

          The agent's ID, such as "cagt_01HX...".

      - `AdminAPIKeyActor object`

        - `type: optional "admin_api_key_actor"`

          default: admin_api_key_actor

        - `admin_api_key_id: string`

        - `ip_address: string`

        - `user_agent: string`

      - `ServiceAccountActor object`

        - `type: optional "service_account_actor"`

          default: service_account_actor

        - `ip_address: string`

        - `service_account_id: string`

        - `user_agent: string`

      - `ScimDirectorySyncActor object`

        - `type: optional "scim_directory_sync_actor"`

          default: scim_directory_sync_actor

        - `directory_id: string`

        - `workos_event_id: string`

        - `idp_connection_type: optional string or null`

      - `FederatedIdentityActor object`

        A federated external workload authenticated via a verified OIDC token.

        Carries the verified issuer, subject, and audience claims from the
        presented JWT.

        - `type: optional "federated_identity_actor"`

          default: federated_identity_actor

        - `issuer: string`

        - `subject: string`

        - `audience: optional array of string`

        - `ip_address: optional string or null`

        - `user_agent: optional string or null`

      - `FederatedActor object`

        An external identity asserted by a trusted provider — a cloud-provider
        gateway or a customer-registered federation issuer — acting without an
        Anthropic-provisioned account or service account.

        - `type: optional "federated_actor"`

          default: federated_actor

        - `provider: Aws or Azure or Gcp or Oidc`

          - `Aws object`

            Asserting party: the AWS account the organization is bound to.

            - `type: optional "aws"`

              default: aws

            - `account_id: string`

            - `signed_principal: string`

              The AWS-signed ARN of the IAM principal that requested the token.

          - `Azure object`

            Asserting party: the Azure subscription the organization is bound to.

            - `type: optional "azure"`

              default: azure

            - `subscription_id: string`

          - `Gcp object`

            Asserting party: the GCP project the organization is bound to.

            - `type: optional "gcp"`

              default: gcp

            - `project_number: string`

          - `Oidc object`

            Asserting party: a customer-registered OIDC federation issuer.

            - `type: optional "oidc"`

              default: oidc

            - `issuer: optional string or null`

              The federation issuer's URL. Null when the presented credential failed verification.

        - `ip_address: optional string or null`

        - `subject: optional string or null`

          The provider's verified identifier for the caller; its form depends on the provider.

        - `user_agent: optional string or null`

      - `AttestedDeviceActor object`

        An attested mobile device authenticated via Apple App Attest.

        - `type: optional "attested_device_actor"`

          default: attested_device_actor

        - `external_client_id: string`

        - `kid_hash: string`

        - `ip_address: optional string or null`

        - `user_agent: optional string or null`

    - `claude_published_artifact_id: string`

      The published artifact's identifier.

    - `id: optional string`

      Unique identifier for the activity e.g. 'activity_abcd1234'

    - `created_at: optional string`

      When this activity occurred.

      format: date-time

    - `organization_id: optional string or null`

      Organization ID this activity is associated with

    - `organization_uuid: optional string or null`

      Organization UUID where the activity occurred. Null when the activity is not tied to an organization (for example, login and logout events or calls to the Compliance API).

  - `ClaudeArtifactPublished object`

    A new version of an artifact was published — for an artifact created in a chat this is the action that made it publicly viewable; for an artifact created outside a chat it is recorded when the artifact is saved, including saves of private artifacts and, for some artifacts, edits to stored content that make no new version, except that such edits, and automatic saves made while a person keeps editing, may be recorded periodically for that person rather than once per save; changes to who can access the artifact are recorded separately as claude_artifact_sharing_updated.

    - `type: optional "claude_artifact_published"`

      default: claude_artifact_published

    - `actor: APIActor or UserActor or UnauthenticatedUserActor or 9 more`

      - `APIActor object`

        - `type: optional "api_actor"`

          default: api_actor

        - `api_key_id: string`

        - `ip_address: string`

        - `user_agent: string`

      - `UserActor object`

        - `type: optional "user_actor"`

          default: user_actor

        - `email_address: string`

          format: email

        - `ip_address: string`

        - `user_agent: string`

        - `user_id: string`

      - `UnauthenticatedUserActor object`

        - `type: optional "unauthenticated_user_actor"`

          default: unauthenticated_user_actor

        - `ip_address: string`

        - `user_agent: string`

        - `unauthenticated_email_address: optional string or null`

          format: email

      - `AnthropicActor object`

        - `type: optional "anthropic_actor"`

          default: anthropic_actor

        - `email_address: optional string or null`

          format: email

      - `SystemActor object`

        Automated background processing performed by Anthropic systems, acting
        without a user or customer credential.

        - `type: optional "system_actor"`

          default: system_actor

        - `service: optional string or null`

          Name of the automated process that performed the action, when known.

      - `AgentActor object`

        An agent acting under its own identity rather than a user's.

        - `type: optional "agent_actor"`

          default: agent_actor

        - `agent_id: string`

          The agent's ID, such as "cagt_01HX...".

      - `AdminAPIKeyActor object`

        - `type: optional "admin_api_key_actor"`

          default: admin_api_key_actor

        - `admin_api_key_id: string`

        - `ip_address: string`

        - `user_agent: string`

      - `ServiceAccountActor object`

        - `type: optional "service_account_actor"`

          default: service_account_actor

        - `ip_address: string`

        - `service_account_id: string`

        - `user_agent: string`

      - `ScimDirectorySyncActor object`

        - `type: optional "scim_directory_sync_actor"`

          default: scim_directory_sync_actor

        - `directory_id: string`

        - `workos_event_id: string`

        - `idp_connection_type: optional string or null`

      - `FederatedIdentityActor object`

        A federated external workload authenticated via a verified OIDC token.

        Carries the verified issuer, subject, and audience claims from the
        presented JWT.

        - `type: optional "federated_identity_actor"`

          default: federated_identity_actor

        - `issuer: string`

        - `subject: string`

        - `audience: optional array of string`

        - `ip_address: optional string or null`

        - `user_agent: optional string or null`

      - `FederatedActor object`

        An external identity asserted by a trusted provider — a cloud-provider
        gateway or a customer-registered federation issuer — acting without an
        Anthropic-provisioned account or service account.

        - `type: optional "federated_actor"`

          default: federated_actor

        - `provider: Aws or Azure or Gcp or Oidc`

          - `Aws object`

            Asserting party: the AWS account the organization is bound to.

            - `type: optional "aws"`

              default: aws

            - `account_id: string`

            - `signed_principal: string`

              The AWS-signed ARN of the IAM principal that requested the token.

          - `Azure object`

            Asserting party: the Azure subscription the organization is bound to.

            - `type: optional "azure"`

              default: azure

            - `subscription_id: string`

          - `Gcp object`

            Asserting party: the GCP project the organization is bound to.

            - `type: optional "gcp"`

              default: gcp

            - `project_number: string`

          - `Oidc object`

            Asserting party: a customer-registered OIDC federation issuer.

            - `type: optional "oidc"`

              default: oidc

            - `issuer: optional string or null`

              The federation issuer's URL. Null when the presented credential failed verification.

        - `ip_address: optional string or null`

        - `subject: optional string or null`

          The provider's verified identifier for the caller; its form depends on the provider.

        - `user_agent: optional string or null`

      - `AttestedDeviceActor object`

        An attested mobile device authenticated via Apple App Attest.

        - `type: optional "attested_device_actor"`

          default: attested_device_actor

        - `external_client_id: string`

        - `kid_hash: string`

        - `ip_address: optional string or null`

        - `user_agent: optional string or null`

    - `artifact_type: string`

      Artifact type (code, html, react, etc.)

    - `claude_published_artifact_id: string`

      The published artifact's identifier.

    - `id: optional string`

      Unique identifier for the activity e.g. 'activity_abcd1234'

    - `actor_outside_organization: optional boolean or null`

      True when the person who published belongs to a different organization than the artifact's owner organization, such as someone invited by email who accepted editor access. Absent on older events; treat absence as false.

    - `claude_artifact_version_id: optional string or null`

      The version identifier recorded as live by this publish.

    - `created_at: optional string`

      When this activity occurred.

      format: date-time

    - `description: optional string or null`

      No longer populated: the gallery-card description supplied at publish time is intentionally omitted from this feed.

    - `is_redeploy: optional boolean or null`

      True when the publish updated an existing artifact; false when the publish created the artifact.

    - `organization_id: optional string or null`

      Organization ID this activity is associated with

    - `organization_uuid: optional string or null`

      Organization UUID where the activity occurred. Null when the activity is not tied to an organization (for example, login and logout events or calls to the Compliance API).

    - `title: string`

      **Deprecated**

      No longer populated. For Code Artifacts (`claude_published_artifact_id` starts with `cart_`), find that artifact in List Code Artifacts: the title is the `name` of its `versions` entry whose `id` equals `claude_artifact_version_id`, while that version is still retained (a `name` equal to the version id means the title is no longer kept). For other artifacts, look up `claude_artifact_version_id` with Get artifact metadata. That id is absent when the publish isn't linked to an artifact version, and neither lookup works once the artifact is deleted.

  - `ClaudeArtifactSharingUpdated object`

    An artifact's sharing settings were updated.

    - `type: optional "claude_artifact_sharing_updated"`

      default: claude_artifact_sharing_updated

    - `actor: APIActor or UserActor or UnauthenticatedUserActor or 9 more`

      - `APIActor object`

        - `type: optional "api_actor"`

          default: api_actor

        - `api_key_id: string`

        - `ip_address: string`

        - `user_agent: string`

      - `UserActor object`

        - `type: optional "user_actor"`

          default: user_actor

        - `email_address: string`

          format: email

        - `ip_address: string`

        - `user_agent: string`

        - `user_id: string`

      - `UnauthenticatedUserActor object`

        - `type: optional "unauthenticated_user_actor"`

          default: unauthenticated_user_actor

        - `ip_address: string`

        - `user_agent: string`

        - `unauthenticated_email_address: optional string or null`

          format: email

      - `AnthropicActor object`

        - `type: optional "anthropic_actor"`

          default: anthropic_actor

        - `email_address: optional string or null`

          format: email

      - `SystemActor object`

        Automated background processing performed by Anthropic systems, acting
        without a user or customer credential.

        - `type: optional "system_actor"`

          default: system_actor

        - `service: optional string or null`

          Name of the automated process that performed the action, when known.

      - `AgentActor object`

        An agent acting under its own identity rather than a user's.

        - `type: optional "agent_actor"`

          default: agent_actor

        - `agent_id: string`

          The agent's ID, such as "cagt_01HX...".

      - `AdminAPIKeyActor object`

        - `type: optional "admin_api_key_actor"`

          default: admin_api_key_actor

        - `admin_api_key_id: string`

        - `ip_address: string`

        - `user_agent: string`

      - `ServiceAccountActor object`

        - `type: optional "service_account_actor"`

          default: service_account_actor

        - `ip_address: string`

        - `service_account_id: string`

        - `user_agent: string`

      - `ScimDirectorySyncActor object`

        - `type: optional "scim_directory_sync_actor"`

          default: scim_directory_sync_actor

        - `directory_id: string`

        - `workos_event_id: string`

        - `idp_connection_type: optional string or null`

      - `FederatedIdentityActor object`

        A federated external workload authenticated via a verified OIDC token.

        Carries the verified issuer, subject, and audience claims from the
        presented JWT.

        - `type: optional "federated_identity_actor"`

          default: federated_identity_actor

        - `issuer: string`

        - `subject: string`

        - `audience: optional array of string`

        - `ip_address: optional string or null`

        - `user_agent: optional string or null`

      - `FederatedActor object`

        An external identity asserted by a trusted provider — a cloud-provider
        gateway or a customer-registered federation issuer — acting without an
        Anthropic-provisioned account or service account.

        - `type: optional "federated_actor"`

          default: federated_actor

        - `provider: Aws or Azure or Gcp or Oidc`

          - `Aws object`

            Asserting party: the AWS account the organization is bound to.

            - `type: optional "aws"`

              default: aws

            - `account_id: string`

            - `signed_principal: string`

              The AWS-signed ARN of the IAM principal that requested the token.

          - `Azure object`

            Asserting party: the Azure subscription the organization is bound to.

            - `type: optional "azure"`

              default: azure

            - `subscription_id: string`

          - `Gcp object`

            Asserting party: the GCP project the organization is bound to.

            - `type: optional "gcp"`

              default: gcp

            - `project_number: string`

          - `Oidc object`

            Asserting party: a customer-registered OIDC federation issuer.

            - `type: optional "oidc"`

              default: oidc

            - `issuer: optional string or null`

              The federation issuer's URL. Null when the presented credential failed verification.

        - `ip_address: optional string or null`

        - `subject: optional string or null`

          The provider's verified identifier for the caller; its form depends on the provider.

        - `user_agent: optional string or null`

      - `AttestedDeviceActor object`

        An attested mobile device authenticated via Apple App Attest.

        - `type: optional "attested_device_actor"`

          default: attested_device_actor

        - `external_client_id: string`

        - `kid_hash: string`

        - `ip_address: optional string or null`

        - `user_agent: optional string or null`

    - `audience: array of Organization or Users or AnyoneWithLink`

      The artifact's own sharing audience after the change. If empty, the artifact itself is not shared with named users, its organization or anyone with the link, but people can still have access in other ways, such as through a folder it is in or a folder above that one. Changes people make to a folder's sharing are recorded as `role_assignment_granted` and `role_assignment_revoked` activities on the folder, and moves as `claude_artifact_moved` and `claude_artifact_folder_moved`.

      - `Organization object`

        Sharing audience: visible to the owning organization.

        - `type: optional "organization"`

          default: organization

      - `Users object`

        Sharing audience: visible to an explicit allowlist of users.

        - `type: optional "users"`

          default: users

      - `AnyoneWithLink object`

        Sharing audience: anyone with the link, including anonymous viewers (an artifact shared to the open internet).

        - `type: optional "anyone_with_link"`

          default: anyone_with_link

    - `claude_artifact_id: string`

      The artifact's identifier.

    - `claude_artifact_version_id: string`

      The artifact version's identifier.

    - `id: optional string`

      Unique identifier for the activity e.g. 'activity_abcd1234'

    - `created_at: optional string`

      When this activity occurred.

      format: date-time

    - `new_mode: optional string or null`

      The read-axis sharing mode after the change: `owner`, `users`, `org`, or `public` (anyone on the internet).

    - `new_user_count: optional number or null`

      The number of accounts on the explicit read allowlist after the change. Only meaningful when `new_mode` is `users`.

    - `new_write_mode: optional string or null`

      The write-axis sharing mode after the change: `owner`, `users`, or `org`.

    - `new_write_user_count: optional number or null`

      The number of accounts on the explicit write allowlist after the change. Only meaningful when `new_write_mode` is `users`.

    - `organization_id: optional string or null`

      Organization ID this activity is associated with

    - `organization_uuid: optional string or null`

      Organization UUID where the activity occurred. Null when the activity is not tied to an organization (for example, login and logout events or calls to the Compliance API).

    - `previous_mode: optional string or null`

      The read-axis sharing mode before the change: `owner`, `users`, `org`, or `public` (anyone on the internet).

    - `previous_read_agent_ids: optional array of string`

      The Claude agents (`cagt_…` identifiers) whose channel held view access to the artifact before the change. Empty when none.

    - `previous_read_group_ids: optional array of string`

      The admin-managed groups (`rbac_group_…` identifiers) whose members held view access to the artifact before the change. Edit access implies view access, so every `previous_write_group_ids` entry also appears here. Empty when none.

    - `previous_user_count: optional number or null`

      The number of accounts on the explicit read allowlist before the change. Only meaningful when `previous_mode` is `users`.

    - `previous_write_agent_ids: optional array of string`

      The Claude agents (`cagt_…` identifiers) whose channel held edit access to the artifact before the change. Empty when none.

    - `previous_write_group_ids: optional array of string`

      The admin-managed groups (`rbac_group_…` identifiers) whose members held edit access to the artifact before the change. Empty when none.

    - `previous_write_mode: optional string or null`

      The write-axis sharing mode before the change: `owner`, `users`, or `org`.

    - `previous_write_user_count: optional number or null`

      The number of accounts on the explicit write allowlist before the change. Only meaningful when `previous_write_mode` is `users`.

    - `read_agent_ids: optional array of string`

      The Claude agents (`cagt_…` identifiers) whose channel holds view access to the artifact after the change. Reflects the standing grants, so it is populated on every sharing update for an artifact shared with agents, not only when an agent grant changed. Empty when none.

    - `read_group_ids: optional array of string`

      The admin-managed groups (`rbac_group_…` identifiers) whose members hold view access to the artifact after the change (including every `write_group_ids` entry). Reflects the standing grants, so it is populated on every sharing update for an artifact shared with groups, not only when a group grant changed. Empty when none.

    - `write_agent_ids: optional array of string`

      The Claude agents (`cagt_…` identifiers) whose channel holds edit access to the artifact after the change. Reflects the standing grants, so it is populated on every sharing update for an artifact shared with agents, not only when an agent grant changed. Empty when none.

    - `write_group_ids: optional array of string`

      The admin-managed groups (`rbac_group_…` identifiers) whose members hold edit access to the artifact after the change. Reflects the standing grants, like `read_group_ids`. Empty when none.

  - `ClaudeArtifactViewed object`

    An artifact was viewed.

    - `type: optional "claude_artifact_viewed"`

      default: claude_artifact_viewed

    - `actor: APIActor or UserActor or UnauthenticatedUserActor or 9 more`

      - `APIActor object`

        - `type: optional "api_actor"`

          default: api_actor

        - `api_key_id: string`

        - `ip_address: string`

        - `user_agent: string`

      - `UserActor object`

        - `type: optional "user_actor"`

          default: user_actor

        - `email_address: string`

          format: email

        - `ip_address: string`

        - `user_agent: string`

        - `user_id: string`

      - `UnauthenticatedUserActor object`

        - `type: optional "unauthenticated_user_actor"`

          default: unauthenticated_user_actor

        - `ip_address: string`

        - `user_agent: string`

        - `unauthenticated_email_address: optional string or null`

          format: email

      - `AnthropicActor object`

        - `type: optional "anthropic_actor"`

          default: anthropic_actor

        - `email_address: optional string or null`

          format: email

      - `SystemActor object`

        Automated background processing performed by Anthropic systems, acting
        without a user or customer credential.

        - `type: optional "system_actor"`

          default: system_actor

        - `service: optional string or null`

          Name of the automated process that performed the action, when known.

      - `AgentActor object`

        An agent acting under its own identity rather than a user's.

        - `type: optional "agent_actor"`

          default: agent_actor

        - `agent_id: string`

          The agent's ID, such as "cagt_01HX...".

      - `AdminAPIKeyActor object`

        - `type: optional "admin_api_key_actor"`

          default: admin_api_key_actor

        - `admin_api_key_id: string`

        - `ip_address: string`

        - `user_agent: string`

      - `ServiceAccountActor object`

        - `type: optional "service_account_actor"`

          default: service_account_actor

        - `ip_address: string`

        - `service_account_id: string`

        - `user_agent: string`

      - `ScimDirectorySyncActor object`

        - `type: optional "scim_directory_sync_actor"`

          default: scim_directory_sync_actor

        - `directory_id: string`

        - `workos_event_id: string`

        - `idp_connection_type: optional string or null`

      - `FederatedIdentityActor object`

        A federated external workload authenticated via a verified OIDC token.

        Carries the verified issuer, subject, and audience claims from the
        presented JWT.

        - `type: optional "federated_identity_actor"`

          default: federated_identity_actor

        - `issuer: string`

        - `subject: string`

        - `audience: optional array of string`

        - `ip_address: optional string or null`

        - `user_agent: optional string or null`

      - `FederatedActor object`

        An external identity asserted by a trusted provider — a cloud-provider
        gateway or a customer-registered federation issuer — acting without an
        Anthropic-provisioned account or service account.

        - `type: optional "federated_actor"`

          default: federated_actor

        - `provider: Aws or Azure or Gcp or Oidc`

          - `Aws object`

            Asserting party: the AWS account the organization is bound to.

            - `type: optional "aws"`

              default: aws

            - `account_id: string`

            - `signed_principal: string`

              The AWS-signed ARN of the IAM principal that requested the token.

          - `Azure object`

            Asserting party: the Azure subscription the organization is bound to.

            - `type: optional "azure"`

              default: azure

            - `subscription_id: string`

          - `Gcp object`

            Asserting party: the GCP project the organization is bound to.

            - `type: optional "gcp"`

              default: gcp

            - `project_number: string`

          - `Oidc object`

            Asserting party: a customer-registered OIDC federation issuer.

            - `type: optional "oidc"`

              default: oidc

            - `issuer: optional string or null`

              The federation issuer's URL. Null when the presented credential failed verification.

        - `ip_address: optional string or null`

        - `subject: optional string or null`

          The provider's verified identifier for the caller; its form depends on the provider.

        - `user_agent: optional string or null`

      - `AttestedDeviceActor object`

        An attested mobile device authenticated via Apple App Attest.

        - `type: optional "attested_device_actor"`

          default: attested_device_actor

        - `external_client_id: string`

        - `kid_hash: string`

        - `ip_address: optional string or null`

        - `user_agent: optional string or null`

    - `claude_artifact_id: string`

      The artifact's identifier.

    - `id: optional string`

      Unique identifier for the activity e.g. 'activity_abcd1234'

    - `claude_artifact_version_id: optional string or null`

      The version of the artifact the user was served, when known.

    - `created_at: optional string`

      When this activity occurred.

      format: date-time

    - `organization_id: optional string or null`

      Organization ID this activity is associated with

    - `organization_uuid: optional string or null`

      Organization UUID where the activity occurred. Null when the activity is not tied to an organization (for example, login and logout events or calls to the Compliance API).

  - `AuditLogExportAccessed object`

    Audit log export file was accessed/downloaded via signed URL.

    - `type: optional "audit_log_export_accessed"`

      default: audit_log_export_accessed

    - `actor: APIActor or UserActor or UnauthenticatedUserActor or 9 more`

      - `APIActor object`

        - `type: optional "api_actor"`

          default: api_actor

        - `api_key_id: string`

        - `ip_address: string`

        - `user_agent: string`

      - `UserActor object`

        - `type: optional "user_actor"`

          default: user_actor

        - `email_address: string`

          format: email

        - `ip_address: string`

        - `user_agent: string`

        - `user_id: string`

      - `UnauthenticatedUserActor object`

        - `type: optional "unauthenticated_user_actor"`

          default: unauthenticated_user_actor

        - `ip_address: string`

        - `user_agent: string`

        - `unauthenticated_email_address: optional string or null`

          format: email

      - `AnthropicActor object`

        - `type: optional "anthropic_actor"`

          default: anthropic_actor

        - `email_address: optional string or null`

          format: email

      - `SystemActor object`

        Automated background processing performed by Anthropic systems, acting
        without a user or customer credential.

        - `type: optional "system_actor"`

          default: system_actor

        - `service: optional string or null`

          Name of the automated process that performed the action, when known.

      - `AgentActor object`

        An agent acting under its own identity rather than a user's.

        - `type: optional "agent_actor"`

          default: agent_actor

        - `agent_id: string`

          The agent's ID, such as "cagt_01HX...".

      - `AdminAPIKeyActor object`

        - `type: optional "admin_api_key_actor"`

          default: admin_api_key_actor

        - `admin_api_key_id: string`

        - `ip_address: string`

        - `user_agent: string`

      - `ServiceAccountActor object`

        - `type: optional "service_account_actor"`

          default: service_account_actor

        - `ip_address: string`

        - `service_account_id: string`

        - `user_agent: string`

      - `ScimDirectorySyncActor object`

        - `type: optional "scim_directory_sync_actor"`

          default: scim_directory_sync_actor

        - `directory_id: string`

        - `workos_event_id: string`

        - `idp_connection_type: optional string or null`

      - `FederatedIdentityActor object`

        A federated external workload authenticated via a verified OIDC token.

        Carries the verified issuer, subject, and audience claims from the
        presented JWT.

        - `type: optional "federated_identity_actor"`

          default: federated_identity_actor

        - `issuer: string`

        - `subject: string`

        - `audience: optional array of string`

        - `ip_address: optional string or null`

        - `user_agent: optional string or null`

      - `FederatedActor object`

        An external identity asserted by a trusted provider — a cloud-provider
        gateway or a customer-registered federation issuer — acting without an
        Anthropic-provisioned account or service account.

        - `type: optional "federated_actor"`

          default: federated_actor

        - `provider: Aws or Azure or Gcp or Oidc`

          - `Aws object`

            Asserting party: the AWS account the organization is bound to.

            - `type: optional "aws"`

              default: aws

            - `account_id: string`

            - `signed_principal: string`

              The AWS-signed ARN of the IAM principal that requested the token.

          - `Azure object`

            Asserting party: the Azure subscription the organization is bound to.

            - `type: optional "azure"`

              default: azure

            - `subscription_id: string`

          - `Gcp object`

            Asserting party: the GCP project the organization is bound to.

            - `type: optional "gcp"`

              default: gcp

            - `project_number: string`

          - `Oidc object`

            Asserting party: a customer-registered OIDC federation issuer.

            - `type: optional "oidc"`

              default: oidc

            - `issuer: optional string or null`

              The federation issuer's URL. Null when the presented credential failed verification.

        - `ip_address: optional string or null`

        - `subject: optional string or null`

          The provider's verified identifier for the caller; its form depends on the provider.

        - `user_agent: optional string or null`

      - `AttestedDeviceActor object`

        An attested mobile device authenticated via Apple App Attest.

        - `type: optional "attested_device_actor"`

          default: attested_device_actor

        - `external_client_id: string`

        - `kid_hash: string`

        - `ip_address: optional string or null`

        - `user_agent: optional string or null`

    - `id: optional string`

      Unique identifier for the activity e.g. 'activity_abcd1234'

    - `created_at: optional string`

      When this activity occurred.

      format: date-time

    - `organization_id: optional string or null`

      Organization ID this activity is associated with

    - `organization_uuid: optional string or null`

      Organization UUID where the activity occurred. Null when the activity is not tied to an organization (for example, login and logout events or calls to the Compliance API).

  - `AuditLogExportStarted object`

    Audit log export was initiated.

    - `type: optional "audit_log_export_started"`

      default: audit_log_export_started

    - `actor: APIActor or UserActor or UnauthenticatedUserActor or 9 more`

      - `APIActor object`

        - `type: optional "api_actor"`

          default: api_actor

        - `api_key_id: string`

        - `ip_address: string`

        - `user_agent: string`

      - `UserActor object`

        - `type: optional "user_actor"`

          default: user_actor

        - `email_address: string`

          format: email

        - `ip_address: string`

        - `user_agent: string`

        - `user_id: string`

      - `UnauthenticatedUserActor object`

        - `type: optional "unauthenticated_user_actor"`

          default: unauthenticated_user_actor

        - `ip_address: string`

        - `user_agent: string`

        - `unauthenticated_email_address: optional string or null`

          format: email

      - `AnthropicActor object`

        - `type: optional "anthropic_actor"`

          default: anthropic_actor

        - `email_address: optional string or null`

          format: email

      - `SystemActor object`

        Automated background processing performed by Anthropic systems, acting
        without a user or customer credential.

        - `type: optional "system_actor"`

          default: system_actor

        - `service: optional string or null`

          Name of the automated process that performed the action, when known.

      - `AgentActor object`

        An agent acting under its own identity rather than a user's.

        - `type: optional "agent_actor"`

          default: agent_actor

        - `agent_id: string`

          The agent's ID, such as "cagt_01HX...".

      - `AdminAPIKeyActor object`

        - `type: optional "admin_api_key_actor"`

          default: admin_api_key_actor

        - `admin_api_key_id: string`

        - `ip_address: string`

        - `user_agent: string`

      - `ServiceAccountActor object`

        - `type: optional "service_account_actor"`

          default: service_account_actor

        - `ip_address: string`

        - `service_account_id: string`

        - `user_agent: string`

      - `ScimDirectorySyncActor object`

        - `type: optional "scim_directory_sync_actor"`

          default: scim_directory_sync_actor

        - `directory_id: string`

        - `workos_event_id: string`

        - `idp_connection_type: optional string or null`

      - `FederatedIdentityActor object`

        A federated external workload authenticated via a verified OIDC token.

        Carries the verified issuer, subject, and audience claims from the
        presented JWT.

        - `type: optional "federated_identity_actor"`

          default: federated_identity_actor

        - `issuer: string`

        - `subject: string`

        - `audience: optional array of string`

        - `ip_address: optional string or null`

        - `user_agent: optional string or null`

      - `FederatedActor object`

        An external identity asserted by a trusted provider — a cloud-provider
        gateway or a customer-registered federation issuer — acting without an
        Anthropic-provisioned account or service account.

        - `type: optional "federated_actor"`

          default: federated_actor

        - `provider: Aws or Azure or Gcp or Oidc`

          - `Aws object`

            Asserting party: the AWS account the organization is bound to.

            - `type: optional "aws"`

              default: aws

            - `account_id: string`

            - `signed_principal: string`

              The AWS-signed ARN of the IAM principal that requested the token.

          - `Azure object`

            Asserting party: the Azure subscription the organization is bound to.

            - `type: optional "azure"`

              default: azure

            - `subscription_id: string`

          - `Gcp object`

            Asserting party: the GCP project the organization is bound to.

            - `type: optional "gcp"`

              default: gcp

            - `project_number: string`

          - `Oidc object`

            Asserting party: a customer-registered OIDC federation issuer.

            - `type: optional "oidc"`

              default: oidc

            - `issuer: optional string or null`

              The federation issuer's URL. Null when the presented credential failed verification.

        - `ip_address: optional string or null`

        - `subject: optional string or null`

          The provider's verified identifier for the caller; its form depends on the provider.

        - `user_agent: optional string or null`

      - `AttestedDeviceActor object`

        An attested mobile device authenticated via Apple App Attest.

        - `type: optional "attested_device_actor"`

          default: attested_device_actor

        - `external_client_id: string`

        - `kid_hash: string`

        - `ip_address: optional string or null`

        - `user_agent: optional string or null`

    - `id: optional string`

      Unique identifier for the activity e.g. 'activity_abcd1234'

    - `created_at: optional string`

      When this activity occurred.

      format: date-time

    - `from_date: optional string or null`

      Start date of the export range

    - `organization_id: optional string or null`

      Organization ID this activity is associated with

    - `organization_uuid: optional string or null`

      Organization UUID where the activity occurred. Null when the activity is not tied to an organization (for example, login and logout events or calls to the Compliance API).

    - `to_date: optional string or null`

      End date of the export range

  - `BillingDetailUpdated object`

    One of the organization's billing details was changed (a value was set or removed, or a change Anthropic proposed was accepted or declined); the value itself is not included.

    - `type: optional "billing_detail_updated"`

      default: billing_detail_updated

    - `action: "proposal_accepted" or "proposal_declined" or "removed" or 2 more`

      What the member did to it.

      - `"proposal_accepted"`

      - `"proposal_declined"`

      - `"removed"`

      - `"set"`

      - `"unspecified"`

    - `actor: APIActor or UserActor or UnauthenticatedUserActor or 9 more`

      - `APIActor object`

        - `type: optional "api_actor"`

          default: api_actor

        - `api_key_id: string`

        - `ip_address: string`

        - `user_agent: string`

      - `UserActor object`

        - `type: optional "user_actor"`

          default: user_actor

        - `email_address: string`

          format: email

        - `ip_address: string`

        - `user_agent: string`

        - `user_id: string`

      - `UnauthenticatedUserActor object`

        - `type: optional "unauthenticated_user_actor"`

          default: unauthenticated_user_actor

        - `ip_address: string`

        - `user_agent: string`

        - `unauthenticated_email_address: optional string or null`

          format: email

      - `AnthropicActor object`

        - `type: optional "anthropic_actor"`

          default: anthropic_actor

        - `email_address: optional string or null`

          format: email

      - `SystemActor object`

        Automated background processing performed by Anthropic systems, acting
        without a user or customer credential.

        - `type: optional "system_actor"`

          default: system_actor

        - `service: optional string or null`

          Name of the automated process that performed the action, when known.

      - `AgentActor object`

        An agent acting under its own identity rather than a user's.

        - `type: optional "agent_actor"`

          default: agent_actor

        - `agent_id: string`

          The agent's ID, such as "cagt_01HX...".

      - `AdminAPIKeyActor object`

        - `type: optional "admin_api_key_actor"`

          default: admin_api_key_actor

        - `admin_api_key_id: string`

        - `ip_address: string`

        - `user_agent: string`

      - `ServiceAccountActor object`

        - `type: optional "service_account_actor"`

          default: service_account_actor

        - `ip_address: string`

        - `service_account_id: string`

        - `user_agent: string`

      - `ScimDirectorySyncActor object`

        - `type: optional "scim_directory_sync_actor"`

          default: scim_directory_sync_actor

        - `directory_id: string`

        - `workos_event_id: string`

        - `idp_connection_type: optional string or null`

      - `FederatedIdentityActor object`

        A federated external workload authenticated via a verified OIDC token.

        Carries the verified issuer, subject, and audience claims from the
        presented JWT.

        - `type: optional "federated_identity_actor"`

          default: federated_identity_actor

        - `issuer: string`

        - `subject: string`

        - `audience: optional array of string`

        - `ip_address: optional string or null`

        - `user_agent: optional string or null`

      - `FederatedActor object`

        An external identity asserted by a trusted provider — a cloud-provider
        gateway or a customer-registered federation issuer — acting without an
        Anthropic-provisioned account or service account.

        - `type: optional "federated_actor"`

          default: federated_actor

        - `provider: Aws or Azure or Gcp or Oidc`

          - `Aws object`

            Asserting party: the AWS account the organization is bound to.

            - `type: optional "aws"`

              default: aws

            - `account_id: string`

            - `signed_principal: string`

              The AWS-signed ARN of the IAM principal that requested the token.

          - `Azure object`

            Asserting party: the Azure subscription the organization is bound to.

            - `type: optional "azure"`

              default: azure

            - `subscription_id: string`

          - `Gcp object`

            Asserting party: the GCP project the organization is bound to.

            - `type: optional "gcp"`

              default: gcp

            - `project_number: string`

          - `Oidc object`

            Asserting party: a customer-registered OIDC federation issuer.

            - `type: optional "oidc"`

              default: oidc

            - `issuer: optional string or null`

              The federation issuer's URL. Null when the presented credential failed verification.

        - `ip_address: optional string or null`

        - `subject: optional string or null`

          The provider's verified identifier for the caller; its form depends on the provider.

        - `user_agent: optional string or null`

      - `AttestedDeviceActor object`

        An attested mobile device authenticated via Apple App Attest.

        - `type: optional "attested_device_actor"`

          default: attested_device_actor

        - `external_client_id: string`

        - `kid_hash: string`

        - `ip_address: optional string or null`

        - `user_agent: optional string or null`

    - `field: "billing_address" or "currency" or "invoice_emails" or 5 more`

      The billing detail that was changed.

      - `"billing_address"`

      - `"currency"`

      - `"invoice_emails"`

      - `"legal_name"`

      - `"payment_terms"`

      - `"purchase_order"`

      - `"tax_ids"`

      - `"unspecified"`

    - `id: optional string`

      Unique identifier for the activity e.g. 'activity_abcd1234'

    - `created_at: optional string`

      When this activity occurred.

      format: date-time

    - `organization_id: optional string or null`

      Organization ID this activity is associated with

    - `organization_uuid: optional string or null`

      Organization UUID where the activity occurred. Null when the activity is not tied to an organization (for example, login and logout events or calls to the Compliance API).

  - `BillingEmailsUpdated object`

    The organization's billing email recipients were updated.

    - `type: optional "billing_emails_updated"`

      default: billing_emails_updated

    - `actor: APIActor or UserActor or UnauthenticatedUserActor or 9 more`

      - `APIActor object`

        - `type: optional "api_actor"`

          default: api_actor

        - `api_key_id: string`

        - `ip_address: string`

        - `user_agent: string`

      - `UserActor object`

        - `type: optional "user_actor"`

          default: user_actor

        - `email_address: string`

          format: email

        - `ip_address: string`

        - `user_agent: string`

        - `user_id: string`

      - `UnauthenticatedUserActor object`

        - `type: optional "unauthenticated_user_actor"`

          default: unauthenticated_user_actor

        - `ip_address: string`

        - `user_agent: string`

        - `unauthenticated_email_address: optional string or null`

          format: email

      - `AnthropicActor object`

        - `type: optional "anthropic_actor"`

          default: anthropic_actor

        - `email_address: optional string or null`

          format: email

      - `SystemActor object`

        Automated background processing performed by Anthropic systems, acting
        without a user or customer credential.

        - `type: optional "system_actor"`

          default: system_actor

        - `service: optional string or null`

          Name of the automated process that performed the action, when known.

      - `AgentActor object`

        An agent acting under its own identity rather than a user's.

        - `type: optional "agent_actor"`

          default: agent_actor

        - `agent_id: string`

          The agent's ID, such as "cagt_01HX...".

      - `AdminAPIKeyActor object`

        - `type: optional "admin_api_key_actor"`

          default: admin_api_key_actor

        - `admin_api_key_id: string`

        - `ip_address: string`

        - `user_agent: string`

      - `ServiceAccountActor object`

        - `type: optional "service_account_actor"`

          default: service_account_actor

        - `ip_address: string`

        - `service_account_id: string`

        - `user_agent: string`

      - `ScimDirectorySyncActor object`

        - `type: optional "scim_directory_sync_actor"`

          default: scim_directory_sync_actor

        - `directory_id: string`

        - `workos_event_id: string`

        - `idp_connection_type: optional string or null`

      - `FederatedIdentityActor object`

        A federated external workload authenticated via a verified OIDC token.

        Carries the verified issuer, subject, and audience claims from the
        presented JWT.

        - `type: optional "federated_identity_actor"`

          default: federated_identity_actor

        - `issuer: string`

        - `subject: string`

        - `audience: optional array of string`

        - `ip_address: optional string or null`

        - `user_agent: optional string or null`

      - `FederatedActor object`

        An external identity asserted by a trusted provider — a cloud-provider
        gateway or a customer-registered federation issuer — acting without an
        Anthropic-provisioned account or service account.

        - `type: optional "federated_actor"`

          default: federated_actor

        - `provider: Aws or Azure or Gcp or Oidc`

          - `Aws object`

            Asserting party: the AWS account the organization is bound to.

            - `type: optional "aws"`

              default: aws

            - `account_id: string`

            - `signed_principal: string`

              The AWS-signed ARN of the IAM principal that requested the token.

          - `Azure object`

            Asserting party: the Azure subscription the organization is bound to.

            - `type: optional "azure"`

              default: azure

            - `subscription_id: string`

          - `Gcp object`

            Asserting party: the GCP project the organization is bound to.

            - `type: optional "gcp"`

              default: gcp

            - `project_number: string`

          - `Oidc object`

            Asserting party: a customer-registered OIDC federation issuer.

            - `type: optional "oidc"`

              default: oidc

            - `issuer: optional string or null`

              The federation issuer's URL. Null when the presented credential failed verification.

        - `ip_address: optional string or null`

        - `subject: optional string or null`

          The provider's verified identifier for the caller; its form depends on the provider.

        - `user_agent: optional string or null`

      - `AttestedDeviceActor object`

        An attested mobile device authenticated via Apple App Attest.

        - `type: optional "attested_device_actor"`

          default: attested_device_actor

        - `external_client_id: string`

        - `kid_hash: string`

        - `ip_address: optional string or null`

        - `user_agent: optional string or null`

    - `id: optional string`

      Unique identifier for the activity e.g. 'activity_abcd1234'

    - `cc_email_count: optional number or null`

      Number of 'cc' email recipients.

    - `created_at: optional string`

      When this activity occurred.

      format: date-time

    - `organization_id: optional string or null`

      Organization ID this activity is associated with

    - `organization_uuid: optional string or null`

      Organization UUID where the activity occurred. Null when the activity is not tied to an organization (for example, login and logout events or calls to the Compliance API).

    - `primary_email_set: optional boolean or null`

      Whether a primary billing email is configured.

    - `to_email_count: optional number or null`

      Number of 'to' email recipients.

  - `CcrAgentCreated object`

    A Claude Code agent was created.

    - `type: optional "ccr_agent_created"`

      default: ccr_agent_created

    - `actor: APIActor or UserActor or UnauthenticatedUserActor or 9 more`

      - `APIActor object`

        - `type: optional "api_actor"`

          default: api_actor

        - `api_key_id: string`

        - `ip_address: string`

        - `user_agent: string`

      - `UserActor object`

        - `type: optional "user_actor"`

          default: user_actor

        - `email_address: string`

          format: email

        - `ip_address: string`

        - `user_agent: string`

        - `user_id: string`

      - `UnauthenticatedUserActor object`

        - `type: optional "unauthenticated_user_actor"`

          default: unauthenticated_user_actor

        - `ip_address: string`

        - `user_agent: string`

        - `unauthenticated_email_address: optional string or null`

          format: email

      - `AnthropicActor object`

        - `type: optional "anthropic_actor"`

          default: anthropic_actor

        - `email_address: optional string or null`

          format: email

      - `SystemActor object`

        Automated background processing performed by Anthropic systems, acting
        without a user or customer credential.

        - `type: optional "system_actor"`

          default: system_actor

        - `service: optional string or null`

          Name of the automated process that performed the action, when known.

      - `AgentActor object`

        An agent acting under its own identity rather than a user's.

        - `type: optional "agent_actor"`

          default: agent_actor

        - `agent_id: string`

          The agent's ID, such as "cagt_01HX...".

      - `AdminAPIKeyActor object`

        - `type: optional "admin_api_key_actor"`

          default: admin_api_key_actor

        - `admin_api_key_id: string`

        - `ip_address: string`

        - `user_agent: string`

      - `ServiceAccountActor object`

        - `type: optional "service_account_actor"`

          default: service_account_actor

        - `ip_address: string`

        - `service_account_id: string`

        - `user_agent: string`

      - `ScimDirectorySyncActor object`

        - `type: optional "scim_directory_sync_actor"`

          default: scim_directory_sync_actor

        - `directory_id: string`

        - `workos_event_id: string`

        - `idp_connection_type: optional string or null`

      - `FederatedIdentityActor object`

        A federated external workload authenticated via a verified OIDC token.

        Carries the verified issuer, subject, and audience claims from the
        presented JWT.

        - `type: optional "federated_identity_actor"`

          default: federated_identity_actor

        - `issuer: string`

        - `subject: string`

        - `audience: optional array of string`

        - `ip_address: optional string or null`

        - `user_agent: optional string or null`

      - `FederatedActor object`

        An external identity asserted by a trusted provider — a cloud-provider
        gateway or a customer-registered federation issuer — acting without an
        Anthropic-provisioned account or service account.

        - `type: optional "federated_actor"`

          default: federated_actor

        - `provider: Aws or Azure or Gcp or Oidc`

          - `Aws object`

            Asserting party: the AWS account the organization is bound to.

            - `type: optional "aws"`

              default: aws

            - `account_id: string`

            - `signed_principal: string`

              The AWS-signed ARN of the IAM principal that requested the token.

          - `Azure object`

            Asserting party: the Azure subscription the organization is bound to.

            - `type: optional "azure"`

              default: azure

            - `subscription_id: string`

          - `Gcp object`

            Asserting party: the GCP project the organization is bound to.

            - `type: optional "gcp"`

              default: gcp

            - `project_number: string`

          - `Oidc object`

            Asserting party: a customer-registered OIDC federation issuer.

            - `type: optional "oidc"`

              default: oidc

            - `issuer: optional string or null`

              The federation issuer's URL. Null when the presented credential failed verification.

        - `ip_address: optional string or null`

        - `subject: optional string or null`

          The provider's verified identifier for the caller; its form depends on the provider.

        - `user_agent: optional string or null`

      - `AttestedDeviceActor object`

        An attested mobile device authenticated via Apple App Attest.

        - `type: optional "attested_device_actor"`

          default: attested_device_actor

        - `external_client_id: string`

        - `kid_hash: string`

        - `ip_address: optional string or null`

        - `user_agent: optional string or null`

    - `agent_id: string`

      The agent that was created, e.g. "cagt_01HX...".

    - `default_source_urls_truncated: boolean`

      Whether default_source_urls was capped and omits some of the granted repositories.

    - `display_name: string`

      The agent's display name at creation time.

    - `omitted_source_url_count: number`

      Number of default repository entries that could not be safely rendered as a credential-free URL and were omitted from default_source_urls. A non-zero value with an empty list means repositories were granted but could not be displayed — not that all repositories were removed.

    - `slug: string`

      The agent's URL-safe identifier, unique within the organization.

    - `id: optional string`

      Unique identifier for the activity e.g. 'activity_abcd1234'

    - `created_at: optional string`

      When this activity occurred.

      format: date-time

    - `default_source_urls: optional array of string`

      The repository URLs the agent works on by default, reduced to scheme, host, and path — credentials and query parameters are never included. Empty with a zero omitted_source_url_count means the agent was created without any default repositories; empty with a non-zero count means repositories were granted but could not be safely rendered. At most 100 entries are included; default_source_urls_truncated indicates when more were granted.

    - `delegation_result_policy: optional string or null`

      Whether members review results before Claude posts them, for Claude Tag tasks that use a member's personal connectors: "choice" (each member chooses), "review" (members review every result), or "direct" (reviewing every result is not offered). Owners set it for the whole organization, on the organization-level agent. A value stored earlier on a workspace's or channel's agent can still apply there. Takes effect only on the Enterprise plan. Omitted when the agent has no value of its own.

    - `guest_policy: optional string or null`

      Whether the agent responds in Slack channels that include guest users, and in Slack Connect channels shared with other organizations: "allow", "restrict", or "channel" (the agent responds, using only that channel's own content and configuration). In Slack Connect channels "allow" gives at most "channel" access. Omitted when the agent inherits the default policy.

    - `organization_id: optional string or null`

      Organization ID this activity is associated with

    - `organization_uuid: optional string or null`

      Organization UUID where the activity occurred. Null when the activity is not tied to an organization (for example, login and logout events or calls to the Compliance API).

    - `slack_alias: optional string or null`

      The Slack trigger word that routes mentions to this agent. An empty value means the agent responds to bare "@Claude" mentions. Omitted when the agent is not addressable from Slack.

  - `CcrAgentDeleted object`

    A Claude Code agent was deleted.

    - `type: optional "ccr_agent_deleted"`

      default: ccr_agent_deleted

    - `actor: APIActor or UserActor or UnauthenticatedUserActor or 9 more`

      - `APIActor object`

        - `type: optional "api_actor"`

          default: api_actor

        - `api_key_id: string`

        - `ip_address: string`

        - `user_agent: string`

      - `UserActor object`

        - `type: optional "user_actor"`

          default: user_actor

        - `email_address: string`

          format: email

        - `ip_address: string`

        - `user_agent: string`

        - `user_id: string`

      - `UnauthenticatedUserActor object`

        - `type: optional "unauthenticated_user_actor"`

          default: unauthenticated_user_actor

        - `ip_address: string`

        - `user_agent: string`

        - `unauthenticated_email_address: optional string or null`

          format: email

      - `AnthropicActor object`

        - `type: optional "anthropic_actor"`

          default: anthropic_actor

        - `email_address: optional string or null`

          format: email

      - `SystemActor object`

        Automated background processing performed by Anthropic systems, acting
        without a user or customer credential.

        - `type: optional "system_actor"`

          default: system_actor

        - `service: optional string or null`

          Name of the automated process that performed the action, when known.

      - `AgentActor object`

        An agent acting under its own identity rather than a user's.

        - `type: optional "agent_actor"`

          default: agent_actor

        - `agent_id: string`

          The agent's ID, such as "cagt_01HX...".

      - `AdminAPIKeyActor object`

        - `type: optional "admin_api_key_actor"`

          default: admin_api_key_actor

        - `admin_api_key_id: string`

        - `ip_address: string`

        - `user_agent: string`

      - `ServiceAccountActor object`

        - `type: optional "service_account_actor"`

          default: service_account_actor

        - `ip_address: string`

        - `service_account_id: string`

        - `user_agent: string`

      - `ScimDirectorySyncActor object`

        - `type: optional "scim_directory_sync_actor"`

          default: scim_directory_sync_actor

        - `directory_id: string`

        - `workos_event_id: string`

        - `idp_connection_type: optional string or null`

      - `FederatedIdentityActor object`

        A federated external workload authenticated via a verified OIDC token.

        Carries the verified issuer, subject, and audience claims from the
        presented JWT.

        - `type: optional "federated_identity_actor"`

          default: federated_identity_actor

        - `issuer: string`

        - `subject: string`

        - `audience: optional array of string`

        - `ip_address: optional string or null`

        - `user_agent: optional string or null`

      - `FederatedActor object`

        An external identity asserted by a trusted provider — a cloud-provider
        gateway or a customer-registered federation issuer — acting without an
        Anthropic-provisioned account or service account.

        - `type: optional "federated_actor"`

          default: federated_actor

        - `provider: Aws or Azure or Gcp or Oidc`

          - `Aws object`

            Asserting party: the AWS account the organization is bound to.

            - `type: optional "aws"`

              default: aws

            - `account_id: string`

            - `signed_principal: string`

              The AWS-signed ARN of the IAM principal that requested the token.

          - `Azure object`

            Asserting party: the Azure subscription the organization is bound to.

            - `type: optional "azure"`

              default: azure

            - `subscription_id: string`

          - `Gcp object`

            Asserting party: the GCP project the organization is bound to.

            - `type: optional "gcp"`

              default: gcp

            - `project_number: string`

          - `Oidc object`

            Asserting party: a customer-registered OIDC federation issuer.

            - `type: optional "oidc"`

              default: oidc

            - `issuer: optional string or null`

              The federation issuer's URL. Null when the presented credential failed verification.

        - `ip_address: optional string or null`

        - `subject: optional string or null`

          The provider's verified identifier for the caller; its form depends on the provider.

        - `user_agent: optional string or null`

      - `AttestedDeviceActor object`

        An attested mobile device authenticated via Apple App Attest.

        - `type: optional "attested_device_actor"`

          default: attested_device_actor

        - `external_client_id: string`

        - `kid_hash: string`

        - `ip_address: optional string or null`

        - `user_agent: optional string or null`

    - `agent_id: string`

      The agent that was deleted, e.g. "cagt_01HX...".

    - `cascaded_agent_ids_truncated: boolean`

      True when the request that deleted agent_id deleted more agents with it than cascaded_agent_ids lists, which is capped at 100. Always false on an event whose cascaded_from_agent_id is set.

    - `id: optional string`

      Unique identifier for the activity e.g. 'activity_abcd1234'

    - `cascaded_agent_ids: optional array of string`

      Agents assigned to individual Slack channels that the same request also deleted because agent_id was the agent assigned to their entire Slack workspace. Each of them normally also has an event of its own, whose cascaded_from_agent_id is this agent_id. That event can be dated later than this one. Earlier deletions may have no such events, and others may lack some. To count deleted agents without counting one twice, count distinct agent IDs across agent_id and this list. Empty when no such agents were deleted, and always empty on an event whose cascaded_from_agent_id is set. Capped at 100 entries; cascaded_agent_ids_truncated is set when more were deleted.

    - `cascaded_from_agent_id: optional string or null`

      When set, the Slack workspace's dedicated agent whose deletion attempt caused this agent to be deleted. The parent's own deletion may have failed after the cascade committed — check for a separate event with agent_id = cascaded_from_agent_id to confirm. Unset on a direct deletion.

    - `created_at: optional string`

      When this activity occurred.

      format: date-time

    - `organization_id: optional string or null`

      Organization ID this activity is associated with

    - `organization_uuid: optional string or null`

      Organization UUID where the activity occurred. Null when the activity is not tied to an organization (for example, login and logout events or calls to the Compliance API).

  - `CcrAgentProxyAnthropicOidcTokenExchanged object`

    The Claude Code agent proxy exchanged a minted identity token for short-lived credentials in the organization's own cloud. Recorded for exchange targets only (such as "aws" and "gcp"; the "direct" target has no exchange step). One event is recorded per exchange call; a request served from the proxy's exchanged-credential cache does not exchange again and is not recorded here. Per-request detail for traffic the credentials were injected into is available in the agent proxy network events.

    - `type: optional "ccr_agent_proxy_anthropic_oidc_token_exchanged"`

      default: ccr_agent_proxy_anthropic_oidc_token_exchanged

    - `actor: APIActor or UserActor or UnauthenticatedUserActor or 9 more`

      - `APIActor object`

        - `type: optional "api_actor"`

          default: api_actor

        - `api_key_id: string`

        - `ip_address: string`

        - `user_agent: string`

      - `UserActor object`

        - `type: optional "user_actor"`

          default: user_actor

        - `email_address: string`

          format: email

        - `ip_address: string`

        - `user_agent: string`

        - `user_id: string`

      - `UnauthenticatedUserActor object`

        - `type: optional "unauthenticated_user_actor"`

          default: unauthenticated_user_actor

        - `ip_address: string`

        - `user_agent: string`

        - `unauthenticated_email_address: optional string or null`

          format: email

      - `AnthropicActor object`

        - `type: optional "anthropic_actor"`

          default: anthropic_actor

        - `email_address: optional string or null`

          format: email

      - `SystemActor object`

        Automated background processing performed by Anthropic systems, acting
        without a user or customer credential.

        - `type: optional "system_actor"`

          default: system_actor

        - `service: optional string or null`

          Name of the automated process that performed the action, when known.

      - `AgentActor object`

        An agent acting under its own identity rather than a user's.

        - `type: optional "agent_actor"`

          default: agent_actor

        - `agent_id: string`

          The agent's ID, such as "cagt_01HX...".

      - `AdminAPIKeyActor object`

        - `type: optional "admin_api_key_actor"`

          default: admin_api_key_actor

        - `admin_api_key_id: string`

        - `ip_address: string`

        - `user_agent: string`

      - `ServiceAccountActor object`

        - `type: optional "service_account_actor"`

          default: service_account_actor

        - `ip_address: string`

        - `service_account_id: string`

        - `user_agent: string`

      - `ScimDirectorySyncActor object`

        - `type: optional "scim_directory_sync_actor"`

          default: scim_directory_sync_actor

        - `directory_id: string`

        - `workos_event_id: string`

        - `idp_connection_type: optional string or null`

      - `FederatedIdentityActor object`

        A federated external workload authenticated via a verified OIDC token.

        Carries the verified issuer, subject, and audience claims from the
        presented JWT.

        - `type: optional "federated_identity_actor"`

          default: federated_identity_actor

        - `issuer: string`

        - `subject: string`

        - `audience: optional array of string`

        - `ip_address: optional string or null`

        - `user_agent: optional string or null`

      - `FederatedActor object`

        An external identity asserted by a trusted provider — a cloud-provider
        gateway or a customer-registered federation issuer — acting without an
        Anthropic-provisioned account or service account.

        - `type: optional "federated_actor"`

          default: federated_actor

        - `provider: Aws or Azure or Gcp or Oidc`

          - `Aws object`

            Asserting party: the AWS account the organization is bound to.

            - `type: optional "aws"`

              default: aws

            - `account_id: string`

            - `signed_principal: string`

              The AWS-signed ARN of the IAM principal that requested the token.

          - `Azure object`

            Asserting party: the Azure subscription the organization is bound to.

            - `type: optional "azure"`

              default: azure

            - `subscription_id: string`

          - `Gcp object`

            Asserting party: the GCP project the organization is bound to.

            - `type: optional "gcp"`

              default: gcp

            - `project_number: string`

          - `Oidc object`

            Asserting party: a customer-registered OIDC federation issuer.

            - `type: optional "oidc"`

              default: oidc

            - `issuer: optional string or null`

              The federation issuer's URL. Null when the presented credential failed verification.

        - `ip_address: optional string or null`

        - `subject: optional string or null`

          The provider's verified identifier for the caller; its form depends on the provider.

        - `user_agent: optional string or null`

      - `AttestedDeviceActor object`

        An attested mobile device authenticated via Apple App Attest.

        - `type: optional "attested_device_actor"`

          default: attested_device_actor

        - `external_client_id: string`

        - `kid_hash: string`

        - `ip_address: optional string or null`

        - `user_agent: optional string or null`

    - `agent_id: string`

      The Claude Code agent that owns the session, e.g. "cagt_01HX...". Empty when the session is not owned by an agent.

    - `credential_id: string`

      The credential row the exchange ran for, e.g. "apc_01HX...".

    - `profile_id: string`

      The agent proxy profile the credential belongs to, e.g. "capp_01HX...".

    - `role_arn: string`

      The IAM role the token was exchanged for ("aws" target), e.g. "arn:aws:iam::123456789012:role/example-role". Empty for other targets.

    - `role_session_name: string`

      The role session name the temporary credentials were issued under ("aws" target), matching the session name recorded in the organization's own AWS CloudTrail log. Empty for other targets.

    - `service_account: string`

      The Google Cloud service account the federated token was exchanged into ("gcp" target), e.g. "example@example-project.iam.gserviceaccount.com". Empty when the federated token was used directly, and for other targets.

    - `session_id: string`

      The Claude Code session whose request triggered the exchange, e.g. "cse_01HX..." or "session_01HX..." (the session's ID is carried in whichever tagged form the session's credential presented).

    - `target: string`

      The credential's configured target, e.g. "aws" or "gcp".

    - `id: optional string`

      Unique identifier for the activity e.g. 'activity_abcd1234'

    - `created_at: optional string`

      When this activity occurred.

      format: date-time

    - `credentials_expire_at: optional string or null`

      When the exchanged cloud credentials expire. Unset when the cloud provider did not return a lifetime; such credentials were used for the single triggering request and not cached.

      format: date-time

    - `organization_id: optional string or null`

      Organization ID this activity is associated with

    - `organization_uuid: optional string or null`

      Organization UUID where the activity occurred. Null when the activity is not tied to an organization (for example, login and logout events or calls to the Compliance API).

    - `slack_threads: optional array of object`

      The Slack threads in the session's provenance, when the session originated from Slack. At most 64 entries are included.

      - `channel_id: string`

        The Slack channel ID, e.g. "C0123ABCDE".

      - `enterprise_id: string`

        The Slack Enterprise Grid organization ID, e.g. "E0123ABCDE". Empty for workspaces that are not part of an Enterprise Grid.

      - `team_id: string`

        The Slack workspace (team) ID, e.g. "T0123ABCDE".

      - `thread_ts: string`

        The Slack thread timestamp within the channel, e.g. "1714000000.123456". Empty when no thread is recorded, for example for a session bound to a whole channel, or one that began before its thread existed.

  - `CcrAgentProxyAnthropicOidcTokenMinted object`

    The Claude Code agent proxy minted a short-lived identity token for an anthropic_oidc credential. One event is recorded per fresh token issuance; a request served from the proxy's short-lived token cache does not mint a new token and is not recorded here. Per-request detail for traffic the credential was injected into is available in the agent proxy network events.

    - `type: optional "ccr_agent_proxy_anthropic_oidc_token_minted"`

      default: ccr_agent_proxy_anthropic_oidc_token_minted

    - `actor: APIActor or UserActor or UnauthenticatedUserActor or 9 more`

      - `APIActor object`

        - `type: optional "api_actor"`

          default: api_actor

        - `api_key_id: string`

        - `ip_address: string`

        - `user_agent: string`

      - `UserActor object`

        - `type: optional "user_actor"`

          default: user_actor

        - `email_address: string`

          format: email

        - `ip_address: string`

        - `user_agent: string`

        - `user_id: string`

      - `UnauthenticatedUserActor object`

        - `type: optional "unauthenticated_user_actor"`

          default: unauthenticated_user_actor

        - `ip_address: string`

        - `user_agent: string`

        - `unauthenticated_email_address: optional string or null`

          format: email

      - `AnthropicActor object`

        - `type: optional "anthropic_actor"`

          default: anthropic_actor

        - `email_address: optional string or null`

          format: email

      - `SystemActor object`

        Automated background processing performed by Anthropic systems, acting
        without a user or customer credential.

        - `type: optional "system_actor"`

          default: system_actor

        - `service: optional string or null`

          Name of the automated process that performed the action, when known.

      - `AgentActor object`

        An agent acting under its own identity rather than a user's.

        - `type: optional "agent_actor"`

          default: agent_actor

        - `agent_id: string`

          The agent's ID, such as "cagt_01HX...".

      - `AdminAPIKeyActor object`

        - `type: optional "admin_api_key_actor"`

          default: admin_api_key_actor

        - `admin_api_key_id: string`

        - `ip_address: string`

        - `user_agent: string`

      - `ServiceAccountActor object`

        - `type: optional "service_account_actor"`

          default: service_account_actor

        - `ip_address: string`

        - `service_account_id: string`

        - `user_agent: string`

      - `ScimDirectorySyncActor object`

        - `type: optional "scim_directory_sync_actor"`

          default: scim_directory_sync_actor

        - `directory_id: string`

        - `workos_event_id: string`

        - `idp_connection_type: optional string or null`

      - `FederatedIdentityActor object`

        A federated external workload authenticated via a verified OIDC token.

        Carries the verified issuer, subject, and audience claims from the
        presented JWT.

        - `type: optional "federated_identity_actor"`

          default: federated_identity_actor

        - `issuer: string`

        - `subject: string`

        - `audience: optional array of string`

        - `ip_address: optional string or null`

        - `user_agent: optional string or null`

      - `FederatedActor object`

        An external identity asserted by a trusted provider — a cloud-provider
        gateway or a customer-registered federation issuer — acting without an
        Anthropic-provisioned account or service account.

        - `type: optional "federated_actor"`

          default: federated_actor

        - `provider: Aws or Azure or Gcp or Oidc`

          - `Aws object`

            Asserting party: the AWS account the organization is bound to.

            - `type: optional "aws"`

              default: aws

            - `account_id: string`

            - `signed_principal: string`

              The AWS-signed ARN of the IAM principal that requested the token.

          - `Azure object`

            Asserting party: the Azure subscription the organization is bound to.

            - `type: optional "azure"`

              default: azure

            - `subscription_id: string`

          - `Gcp object`

            Asserting party: the GCP project the organization is bound to.

            - `type: optional "gcp"`

              default: gcp

            - `project_number: string`

          - `Oidc object`

            Asserting party: a customer-registered OIDC federation issuer.

            - `type: optional "oidc"`

              default: oidc

            - `issuer: optional string or null`

              The federation issuer's URL. Null when the presented credential failed verification.

        - `ip_address: optional string or null`

        - `subject: optional string or null`

          The provider's verified identifier for the caller; its form depends on the provider.

        - `user_agent: optional string or null`

      - `AttestedDeviceActor object`

        An attested mobile device authenticated via Apple App Attest.

        - `type: optional "attested_device_actor"`

          default: attested_device_actor

        - `external_client_id: string`

        - `kid_hash: string`

        - `ip_address: optional string or null`

        - `user_agent: optional string or null`

    - `agent_id: string`

      The Claude Code agent that owns the session, e.g. "cagt_01HX...". Empty when the session is not owned by an agent.

    - `audience: string`

      The minted token's audience: the fixed token-exchange audience for the "aws" target, the credential row's Google workload identity pool provider URL for the "gcp" target, or the row's configured audience for the "direct" target.

    - `credential_id: string`

      The credential row the token was minted for, e.g. "apc_01HX...".

    - `issuance_path: "broker_report" or "direct" or "proxy_record" or "unspecified"`

      Which record of the issuance this event is. Unspecified on events published before this field existed.

      - `"broker_report"`

      - `"direct"`

      - `"proxy_record"`

      - `"unspecified"`

    - `mint_jti: string`

      The identifier of the mint attempt, a bare UUID. One mint through the Claude Tag mint broker produces two minted events that carry the same value, the broker's own report and the agent proxy's record. A reader counts issuances from the broker's reports by distinct report_id. Each non-empty value belongs to at most one issued token. Empty on events for mints that did not travel through the broker.

    - `profile_id: string`

      The agent proxy profile the credential belongs to, e.g. "capp_01HX...".

    - `report_id: string`

      The identity of the mint broker's report itself, a bare UUID. The broker mints it once per report and delivery retries repeat it, so several events carrying one report_id are duplicates of one report and collapse to one issuance. Present on broker_report events only.

    - `session_id: string`

      The Claude Code session whose request triggered the mint, e.g. "cse_01HX..." or "session_01HX..." (the session's ID is carried in whichever tagged form the session's credential presented).

    - `target: string`

      The credential's configured target, e.g. "aws", "gcp", or "direct".

    - `test_mint: string`

      Set when the token was minted by the gateway verification test that runs while an admin registers a custom-gateway audience: "wrong_subject" for the probe token the gateway must reject, "right_subject" for the control token it must accept. Empty for tokens minted for live sessions.

    - `id: optional string`

      Unique identifier for the activity e.g. 'activity_abcd1234'

    - `created_at: optional string`

      When this activity occurred.

      format: date-time

    - `grant_source: optional "bundle_attach_rule" or "profile_binding" or "unspecified" or null`

      What allowed the session to use the credential's profile for this mint: "profile_binding" (a binding of the profile covers the session, such as a binding to its organization or agent; reported even when a rule also applies) or "bundle_attach_rule" (a rule attached the profile to the session's Slack channel). Values may be added over time. Set only on the mint broker's reports, whose issuance_path is `broker_report`. Absent on other events and on events published before this field existed.

      - `"bundle_attach_rule"`

      - `"profile_binding"`

      - `"unspecified"`

    - `organization_id: optional string or null`

      Organization ID this activity is associated with

    - `organization_uuid: optional string or null`

      Organization UUID where the activity occurred. Null when the activity is not tied to an organization (for example, login and logout events or calls to the Compliance API).

    - `slack_threads: optional array of object`

      The Slack threads in the session's provenance, when the session originated from Slack. At most 64 entries are included.

      - `channel_id: string`

        The Slack channel ID, e.g. "C0123ABCDE".

      - `enterprise_id: string`

        The Slack Enterprise Grid organization ID, e.g. "E0123ABCDE". Empty for workspaces that are not part of an Enterprise Grid.

      - `team_id: string`

        The Slack workspace (team) ID, e.g. "T0123ABCDE".

      - `thread_ts: string`

        The Slack thread timestamp within the channel, e.g. "1714000000.123456". Empty when no thread is recorded, for example for a session bound to a whole channel, or one that began before its thread existed.

    - `token_expires_at: optional string or null`

      When the minted token expires.

      format: date-time

    - `token_jti: optional string or null`

      The issued token's unique identifier (its `jti` claim), for matching this event to the token a gateway or cloud provider received; not the same value as mint_jti. Set only when issuance_path is `proxy_record` or `direct`, for live sessions, and only when the identifier could be read.

  - `CcrAgentProxyCredentialCreated object`

    A Claude Code agent proxy credential was created. Credentials hold the secrets the agent proxy injects into requests Claude Code sessions send to approved external services; each credential belongs to an agent proxy profile. Audit events carry only credential names and settings, never the secret material itself.

    - `type: optional "ccr_agent_proxy_credential_created"`

      default: ccr_agent_proxy_credential_created

    - `actor: APIActor or UserActor or UnauthenticatedUserActor or 9 more`

      - `APIActor object`

        - `type: optional "api_actor"`

          default: api_actor

        - `api_key_id: string`

        - `ip_address: string`

        - `user_agent: string`

      - `UserActor object`

        - `type: optional "user_actor"`

          default: user_actor

        - `email_address: string`

          format: email

        - `ip_address: string`

        - `user_agent: string`

        - `user_id: string`

      - `UnauthenticatedUserActor object`

        - `type: optional "unauthenticated_user_actor"`

          default: unauthenticated_user_actor

        - `ip_address: string`

        - `user_agent: string`

        - `unauthenticated_email_address: optional string or null`

          format: email

      - `AnthropicActor object`

        - `type: optional "anthropic_actor"`

          default: anthropic_actor

        - `email_address: optional string or null`

          format: email

      - `SystemActor object`

        Automated background processing performed by Anthropic systems, acting
        without a user or customer credential.

        - `type: optional "system_actor"`

          default: system_actor

        - `service: optional string or null`

          Name of the automated process that performed the action, when known.

      - `AgentActor object`

        An agent acting under its own identity rather than a user's.

        - `type: optional "agent_actor"`

          default: agent_actor

        - `agent_id: string`

          The agent's ID, such as "cagt_01HX...".

      - `AdminAPIKeyActor object`

        - `type: optional "admin_api_key_actor"`

          default: admin_api_key_actor

        - `admin_api_key_id: string`

        - `ip_address: string`

        - `user_agent: string`

      - `ServiceAccountActor object`

        - `type: optional "service_account_actor"`

          default: service_account_actor

        - `ip_address: string`

        - `service_account_id: string`

        - `user_agent: string`

      - `ScimDirectorySyncActor object`

        - `type: optional "scim_directory_sync_actor"`

          default: scim_directory_sync_actor

        - `directory_id: string`

        - `workos_event_id: string`

        - `idp_connection_type: optional string or null`

      - `FederatedIdentityActor object`

        A federated external workload authenticated via a verified OIDC token.

        Carries the verified issuer, subject, and audience claims from the
        presented JWT.

        - `type: optional "federated_identity_actor"`

          default: federated_identity_actor

        - `issuer: string`

        - `subject: string`

        - `audience: optional array of string`

        - `ip_address: optional string or null`

        - `user_agent: optional string or null`

      - `FederatedActor object`

        An external identity asserted by a trusted provider — a cloud-provider
        gateway or a customer-registered federation issuer — acting without an
        Anthropic-provisioned account or service account.

        - `type: optional "federated_actor"`

          default: federated_actor

        - `provider: Aws or Azure or Gcp or Oidc`

          - `Aws object`

            Asserting party: the AWS account the organization is bound to.

            - `type: optional "aws"`

              default: aws

            - `account_id: string`

            - `signed_principal: string`

              The AWS-signed ARN of the IAM principal that requested the token.

          - `Azure object`

            Asserting party: the Azure subscription the organization is bound to.

            - `type: optional "azure"`

              default: azure

            - `subscription_id: string`

          - `Gcp object`

            Asserting party: the GCP project the organization is bound to.

            - `type: optional "gcp"`

              default: gcp

            - `project_number: string`

          - `Oidc object`

            Asserting party: a customer-registered OIDC federation issuer.

            - `type: optional "oidc"`

              default: oidc

            - `issuer: optional string or null`

              The federation issuer's URL. Null when the presented credential failed verification.

        - `ip_address: optional string or null`

        - `subject: optional string or null`

          The provider's verified identifier for the caller; its form depends on the provider.

        - `user_agent: optional string or null`

      - `AttestedDeviceActor object`

        An attested mobile device authenticated via Apple App Attest.

        - `type: optional "attested_device_actor"`

          default: attested_device_actor

        - `external_client_id: string`

        - `kid_hash: string`

        - `ip_address: optional string or null`

        - `user_agent: optional string or null`

    - `credential_id: string`

      The credential that was created, e.g. "apc_01HX...".

    - `credential_type: string`

      The kind of credential, e.g. "bearer", "basic", "github_app", "mtls".

    - `display_name: string`

      The credential's display name.

    - `host_constraint_truncated: boolean`

      Whether host_constraint was capped and omits some of the configured host name patterns.

    - `profile_id: string`

      The agent proxy profile the credential belongs to, e.g. "capp_01HX...".

    - `id: optional string`

      Unique identifier for the activity e.g. 'activity_abcd1234'

    - `authorization_basis: optional object or null`

      How the actor was authorized to create this credential. Absent on system-initiated operations and on credentials created via a provisioning link.

      - `slack_channel_id: string`

        The Slack channel the credential's agent proxy profile is bound to, e.g. "C01ABC...".

      - `slack_enterprise_id: string`

        The Slack Enterprise Grid organization containing the workspace, e.g. "E01ABC...". Empty when the workspace does not belong to an Enterprise Grid organization.

      - `slack_team_id: string`

        The Slack workspace the credential's agent proxy profile is bound to, e.g. "T01ABC...".

      - `via_entitlement_leg: boolean`

        True when the actor's permission came from a custom role assigned in Roles & permissions. False when it came from a built-in Owner or Admin role.

      - `via_full_manage: boolean`

        True when the actor held the organization-wide Claude Tag management permission. False when the actor was instead authorized for the Slack channel identified below, either via the per-channel `claude_tag_channel:manage` permission or, when `via_account_assignment` is true, via a direct channel-manager assignment.

      - `granting_role_ids: optional array of string`

        The tagged IDs of the custom roles that granted the actor the per-channel `claude_tag_channel:manage` permission, e.g. "rbac_role_01HX...". Empty when `via_full_manage` is true (the actor was authorized by the organization-wide permission, so no per-channel role grant was evaluated) and when `via_account_assignment` is true (no role stands behind a direct assignment).

      - `via_account_assignment: optional boolean or null`

        True when the actor was authorized because an owner or admin assigned them directly as a manager of the Slack channel identified below (see ccr_channel_manager_added), rather than through a permission held via a role. When true, `via_full_manage` and `via_entitlement_leg` are false and `granting_role_ids` is empty. Absent on events recorded before direct channel-manager assignments existed; treat absence as false.

    - `created_at: optional string`

      When this activity occurred.

      format: date-time

    - `host_constraint: optional array of string`

      The host name patterns the credential may be sent to, e.g. "api.example.com" or "*.example.com". At most 100 entries are included; host_constraint_truncated indicates when the configured set is larger.

    - `organization_id: optional string or null`

      Organization ID this activity is associated with

    - `organization_uuid: optional string or null`

      Organization UUID where the activity occurred. Null when the activity is not tied to an organization (for example, login and logout events or calls to the Compliance API).

  - `CcrAgentProxyCredentialDeleted object`

    A Claude Code agent proxy credential was deleted. Its secret material was removed and can no longer be sent to any host.

    - `type: optional "ccr_agent_proxy_credential_deleted"`

      default: ccr_agent_proxy_credential_deleted

    - `actor: APIActor or UserActor or UnauthenticatedUserActor or 9 more`

      - `APIActor object`

        - `type: optional "api_actor"`

          default: api_actor

        - `api_key_id: string`

        - `ip_address: string`

        - `user_agent: string`

      - `UserActor object`

        - `type: optional "user_actor"`

          default: user_actor

        - `email_address: string`

          format: email

        - `ip_address: string`

        - `user_agent: string`

        - `user_id: string`

      - `UnauthenticatedUserActor object`

        - `type: optional "unauthenticated_user_actor"`

          default: unauthenticated_user_actor

        - `ip_address: string`

        - `user_agent: string`

        - `unauthenticated_email_address: optional string or null`

          format: email

      - `AnthropicActor object`

        - `type: optional "anthropic_actor"`

          default: anthropic_actor

        - `email_address: optional string or null`

          format: email

      - `SystemActor object`

        Automated background processing performed by Anthropic systems, acting
        without a user or customer credential.

        - `type: optional "system_actor"`

          default: system_actor

        - `service: optional string or null`

          Name of the automated process that performed the action, when known.

      - `AgentActor object`

        An agent acting under its own identity rather than a user's.

        - `type: optional "agent_actor"`

          default: agent_actor

        - `agent_id: string`

          The agent's ID, such as "cagt_01HX...".

      - `AdminAPIKeyActor object`

        - `type: optional "admin_api_key_actor"`

          default: admin_api_key_actor

        - `admin_api_key_id: string`

        - `ip_address: string`

        - `user_agent: string`

      - `ServiceAccountActor object`

        - `type: optional "service_account_actor"`

          default: service_account_actor

        - `ip_address: string`

        - `service_account_id: string`

        - `user_agent: string`

      - `ScimDirectorySyncActor object`

        - `type: optional "scim_directory_sync_actor"`

          default: scim_directory_sync_actor

        - `directory_id: string`

        - `workos_event_id: string`

        - `idp_connection_type: optional string or null`

      - `FederatedIdentityActor object`

        A federated external workload authenticated via a verified OIDC token.

        Carries the verified issuer, subject, and audience claims from the
        presented JWT.

        - `type: optional "federated_identity_actor"`

          default: federated_identity_actor

        - `issuer: string`

        - `subject: string`

        - `audience: optional array of string`

        - `ip_address: optional string or null`

        - `user_agent: optional string or null`

      - `FederatedActor object`

        An external identity asserted by a trusted provider — a cloud-provider
        gateway or a customer-registered federation issuer — acting without an
        Anthropic-provisioned account or service account.

        - `type: optional "federated_actor"`

          default: federated_actor

        - `provider: Aws or Azure or Gcp or Oidc`

          - `Aws object`

            Asserting party: the AWS account the organization is bound to.

            - `type: optional "aws"`

              default: aws

            - `account_id: string`

            - `signed_principal: string`

              The AWS-signed ARN of the IAM principal that requested the token.

          - `Azure object`

            Asserting party: the Azure subscription the organization is bound to.

            - `type: optional "azure"`

              default: azure

            - `subscription_id: string`

          - `Gcp object`

            Asserting party: the GCP project the organization is bound to.

            - `type: optional "gcp"`

              default: gcp

            - `project_number: string`

          - `Oidc object`

            Asserting party: a customer-registered OIDC federation issuer.

            - `type: optional "oidc"`

              default: oidc

            - `issuer: optional string or null`

              The federation issuer's URL. Null when the presented credential failed verification.

        - `ip_address: optional string or null`

        - `subject: optional string or null`

          The provider's verified identifier for the caller; its form depends on the provider.

        - `user_agent: optional string or null`

      - `AttestedDeviceActor object`

        An attested mobile device authenticated via Apple App Attest.

        - `type: optional "attested_device_actor"`

          default: attested_device_actor

        - `external_client_id: string`

        - `kid_hash: string`

        - `ip_address: optional string or null`

        - `user_agent: optional string or null`

    - `credential_id: string`

      The credential that was deleted, e.g. "apc_01HX...".

    - `profile_id: string`

      The agent proxy profile the credential belonged to, e.g. "capp_01HX...". Carried so the deletion can be correlated with the profile's other audit events after the credential row no longer exists.

    - `id: optional string`

      Unique identifier for the activity e.g. 'activity_abcd1234'

    - `authorization_basis: optional object or null`

      How the actor was authorized to delete this credential.

      - `slack_channel_id: string`

        The Slack channel the credential's agent proxy profile is bound to, e.g. "C01ABC...".

      - `slack_enterprise_id: string`

        The Slack Enterprise Grid organization containing the workspace, e.g. "E01ABC...". Empty when the workspace does not belong to an Enterprise Grid organization.

      - `slack_team_id: string`

        The Slack workspace the credential's agent proxy profile is bound to, e.g. "T01ABC...".

      - `via_entitlement_leg: boolean`

        True when the actor's permission came from a custom role assigned in Roles & permissions. False when it came from a built-in Owner or Admin role.

      - `via_full_manage: boolean`

        True when the actor held the organization-wide Claude Tag management permission. False when the actor was instead authorized for the Slack channel identified below, either via the per-channel `claude_tag_channel:manage` permission or, when `via_account_assignment` is true, via a direct channel-manager assignment.

      - `granting_role_ids: optional array of string`

        The tagged IDs of the custom roles that granted the actor the per-channel `claude_tag_channel:manage` permission, e.g. "rbac_role_01HX...". Empty when `via_full_manage` is true (the actor was authorized by the organization-wide permission, so no per-channel role grant was evaluated) and when `via_account_assignment` is true (no role stands behind a direct assignment).

      - `via_account_assignment: optional boolean or null`

        True when the actor was authorized because an owner or admin assigned them directly as a manager of the Slack channel identified below (see ccr_channel_manager_added), rather than through a permission held via a role. When true, `via_full_manage` and `via_entitlement_leg` are false and `granting_role_ids` is empty. Absent on events recorded before direct channel-manager assignments existed; treat absence as false.

    - `created_at: optional string`

      When this activity occurred.

      format: date-time

    - `organization_id: optional string or null`

      Organization ID this activity is associated with

    - `organization_uuid: optional string or null`

      Organization UUID where the activity occurred. Null when the activity is not tied to an organization (for example, login and logout events or calls to the Compliance API).

  - `CcrAgentProxyCredentialRotated object`

    A Claude Code agent proxy credential's secret material was replaced. The replacement keeps the same name, profile, and allowed hosts under a new credential identifier, and everything that referenced the old credential now uses the replacement.

    - `type: optional "ccr_agent_proxy_credential_rotated"`

      default: ccr_agent_proxy_credential_rotated

    - `actor: APIActor or UserActor or UnauthenticatedUserActor or 9 more`

      - `APIActor object`

        - `type: optional "api_actor"`

          default: api_actor

        - `api_key_id: string`

        - `ip_address: string`

        - `user_agent: string`

      - `UserActor object`

        - `type: optional "user_actor"`

          default: user_actor

        - `email_address: string`

          format: email

        - `ip_address: string`

        - `user_agent: string`

        - `user_id: string`

      - `UnauthenticatedUserActor object`

        - `type: optional "unauthenticated_user_actor"`

          default: unauthenticated_user_actor

        - `ip_address: string`

        - `user_agent: string`

        - `unauthenticated_email_address: optional string or null`

          format: email

      - `AnthropicActor object`

        - `type: optional "anthropic_actor"`

          default: anthropic_actor

        - `email_address: optional string or null`

          format: email

      - `SystemActor object`

        Automated background processing performed by Anthropic systems, acting
        without a user or customer credential.

        - `type: optional "system_actor"`

          default: system_actor

        - `service: optional string or null`

          Name of the automated process that performed the action, when known.

      - `AgentActor object`

        An agent acting under its own identity rather than a user's.

        - `type: optional "agent_actor"`

          default: agent_actor

        - `agent_id: string`

          The agent's ID, such as "cagt_01HX...".

      - `AdminAPIKeyActor object`

        - `type: optional "admin_api_key_actor"`

          default: admin_api_key_actor

        - `admin_api_key_id: string`

        - `ip_address: string`

        - `user_agent: string`

      - `ServiceAccountActor object`

        - `type: optional "service_account_actor"`

          default: service_account_actor

        - `ip_address: string`

        - `service_account_id: string`

        - `user_agent: string`

      - `ScimDirectorySyncActor object`

        - `type: optional "scim_directory_sync_actor"`

          default: scim_directory_sync_actor

        - `directory_id: string`

        - `workos_event_id: string`

        - `idp_connection_type: optional string or null`

      - `FederatedIdentityActor object`

        A federated external workload authenticated via a verified OIDC token.

        Carries the verified issuer, subject, and audience claims from the
        presented JWT.

        - `type: optional "federated_identity_actor"`

          default: federated_identity_actor

        - `issuer: string`

        - `subject: string`

        - `audience: optional array of string`

        - `ip_address: optional string or null`

        - `user_agent: optional string or null`

      - `FederatedActor object`

        An external identity asserted by a trusted provider — a cloud-provider
        gateway or a customer-registered federation issuer — acting without an
        Anthropic-provisioned account or service account.

        - `type: optional "federated_actor"`

          default: federated_actor

        - `provider: Aws or Azure or Gcp or Oidc`

          - `Aws object`

            Asserting party: the AWS account the organization is bound to.

            - `type: optional "aws"`

              default: aws

            - `account_id: string`

            - `signed_principal: string`

              The AWS-signed ARN of the IAM principal that requested the token.

          - `Azure object`

            Asserting party: the Azure subscription the organization is bound to.

            - `type: optional "azure"`

              default: azure

            - `subscription_id: string`

          - `Gcp object`

            Asserting party: the GCP project the organization is bound to.

            - `type: optional "gcp"`

              default: gcp

            - `project_number: string`

          - `Oidc object`

            Asserting party: a customer-registered OIDC federation issuer.

            - `type: optional "oidc"`

              default: oidc

            - `issuer: optional string or null`

              The federation issuer's URL. Null when the presented credential failed verification.

        - `ip_address: optional string or null`

        - `subject: optional string or null`

          The provider's verified identifier for the caller; its form depends on the provider.

        - `user_agent: optional string or null`

      - `AttestedDeviceActor object`

        An attested mobile device authenticated via Apple App Attest.

        - `type: optional "attested_device_actor"`

          default: attested_device_actor

        - `external_client_id: string`

        - `kid_hash: string`

        - `ip_address: optional string or null`

        - `user_agent: optional string or null`

    - `credential_id: string`

      The replacement credential, e.g. "apc_01HX...".

    - `credential_type: string`

      The kind of credential, e.g. "bearer", "basic", "github_app", "mtls".

    - `destinations_repointed: number`

      The number of agent proxy destinations that referenced the old credential and now reference the replacement.

    - `display_name: string`

      The credential's display name.

    - `previous_credential_id: string`

      The credential that was replaced, e.g. "apc_01HX...".

    - `profile_id: string`

      The agent proxy profile the credential belongs to, e.g. "capp_01HX...".

    - `rules_repointed: number`

      The number of agent proxy rules that referenced the old credential and now reference the replacement.

    - `id: optional string`

      Unique identifier for the activity e.g. 'activity_abcd1234'

    - `authorization_basis: optional object or null`

      How the actor was authorized to rotate this credential. Absent on automatic rotations initiated by the system rather than by a user.

      - `slack_channel_id: string`

        The Slack channel the credential's agent proxy profile is bound to, e.g. "C01ABC...".

      - `slack_enterprise_id: string`

        The Slack Enterprise Grid organization containing the workspace, e.g. "E01ABC...". Empty when the workspace does not belong to an Enterprise Grid organization.

      - `slack_team_id: string`

        The Slack workspace the credential's agent proxy profile is bound to, e.g. "T01ABC...".

      - `via_entitlement_leg: boolean`

        True when the actor's permission came from a custom role assigned in Roles & permissions. False when it came from a built-in Owner or Admin role.

      - `via_full_manage: boolean`

        True when the actor held the organization-wide Claude Tag management permission. False when the actor was instead authorized for the Slack channel identified below, either via the per-channel `claude_tag_channel:manage` permission or, when `via_account_assignment` is true, via a direct channel-manager assignment.

      - `granting_role_ids: optional array of string`

        The tagged IDs of the custom roles that granted the actor the per-channel `claude_tag_channel:manage` permission, e.g. "rbac_role_01HX...". Empty when `via_full_manage` is true (the actor was authorized by the organization-wide permission, so no per-channel role grant was evaluated) and when `via_account_assignment` is true (no role stands behind a direct assignment).

      - `via_account_assignment: optional boolean or null`

        True when the actor was authorized because an owner or admin assigned them directly as a manager of the Slack channel identified below (see ccr_channel_manager_added), rather than through a permission held via a role. When true, `via_full_manage` and `via_entitlement_leg` are false and `granting_role_ids` is empty. Absent on events recorded before direct channel-manager assignments existed; treat absence as false.

    - `created_at: optional string`

      When this activity occurred.

      format: date-time

    - `organization_id: optional string or null`

      Organization ID this activity is associated with

    - `organization_uuid: optional string or null`

      Organization UUID where the activity occurred. Null when the activity is not tied to an organization (for example, login and logout events or calls to the Compliance API).

  - `CcrAgentProxyCredentialUpdated object`

    A Claude Code agent proxy credential's settings were updated. Only the display name and the allowed host patterns can be updated; the secret material can only be replaced through a rotation.

    - `type: optional "ccr_agent_proxy_credential_updated"`

      default: ccr_agent_proxy_credential_updated

    - `actor: APIActor or UserActor or UnauthenticatedUserActor or 9 more`

      - `APIActor object`

        - `type: optional "api_actor"`

          default: api_actor

        - `api_key_id: string`

        - `ip_address: string`

        - `user_agent: string`

      - `UserActor object`

        - `type: optional "user_actor"`

          default: user_actor

        - `email_address: string`

          format: email

        - `ip_address: string`

        - `user_agent: string`

        - `user_id: string`

      - `UnauthenticatedUserActor object`

        - `type: optional "unauthenticated_user_actor"`

          default: unauthenticated_user_actor

        - `ip_address: string`

        - `user_agent: string`

        - `unauthenticated_email_address: optional string or null`

          format: email

      - `AnthropicActor object`

        - `type: optional "anthropic_actor"`

          default: anthropic_actor

        - `email_address: optional string or null`

          format: email

      - `SystemActor object`

        Automated background processing performed by Anthropic systems, acting
        without a user or customer credential.

        - `type: optional "system_actor"`

          default: system_actor

        - `service: optional string or null`

          Name of the automated process that performed the action, when known.

      - `AgentActor object`

        An agent acting under its own identity rather than a user's.

        - `type: optional "agent_actor"`

          default: agent_actor

        - `agent_id: string`

          The agent's ID, such as "cagt_01HX...".

      - `AdminAPIKeyActor object`

        - `type: optional "admin_api_key_actor"`

          default: admin_api_key_actor

        - `admin_api_key_id: string`

        - `ip_address: string`

        - `user_agent: string`

      - `ServiceAccountActor object`

        - `type: optional "service_account_actor"`

          default: service_account_actor

        - `ip_address: string`

        - `service_account_id: string`

        - `user_agent: string`

      - `ScimDirectorySyncActor object`

        - `type: optional "scim_directory_sync_actor"`

          default: scim_directory_sync_actor

        - `directory_id: string`

        - `workos_event_id: string`

        - `idp_connection_type: optional string or null`

      - `FederatedIdentityActor object`

        A federated external workload authenticated via a verified OIDC token.

        Carries the verified issuer, subject, and audience claims from the
        presented JWT.

        - `type: optional "federated_identity_actor"`

          default: federated_identity_actor

        - `issuer: string`

        - `subject: string`

        - `audience: optional array of string`

        - `ip_address: optional string or null`

        - `user_agent: optional string or null`

      - `FederatedActor object`

        An external identity asserted by a trusted provider — a cloud-provider
        gateway or a customer-registered federation issuer — acting without an
        Anthropic-provisioned account or service account.

        - `type: optional "federated_actor"`

          default: federated_actor

        - `provider: Aws or Azure or Gcp or Oidc`

          - `Aws object`

            Asserting party: the AWS account the organization is bound to.

            - `type: optional "aws"`

              default: aws

            - `account_id: string`

            - `signed_principal: string`

              The AWS-signed ARN of the IAM principal that requested the token.

          - `Azure object`

            Asserting party: the Azure subscription the organization is bound to.

            - `type: optional "azure"`

              default: azure

            - `subscription_id: string`

          - `Gcp object`

            Asserting party: the GCP project the organization is bound to.

            - `type: optional "gcp"`

              default: gcp

            - `project_number: string`

          - `Oidc object`

            Asserting party: a customer-registered OIDC federation issuer.

            - `type: optional "oidc"`

              default: oidc

            - `issuer: optional string or null`

              The federation issuer's URL. Null when the presented credential failed verification.

        - `ip_address: optional string or null`

        - `subject: optional string or null`

          The provider's verified identifier for the caller; its form depends on the provider.

        - `user_agent: optional string or null`

      - `AttestedDeviceActor object`

        An attested mobile device authenticated via Apple App Attest.

        - `type: optional "attested_device_actor"`

          default: attested_device_actor

        - `external_client_id: string`

        - `kid_hash: string`

        - `ip_address: optional string or null`

        - `user_agent: optional string or null`

    - `credential_id: string`

      The credential that was updated, e.g. "apc_01HX...".

    - `display_name: string`

      The credential's display name after the update.

    - `host_constraint_truncated: boolean`

      Whether host_constraint was capped and omits some of the configured host name patterns.

    - `profile_id: string`

      The agent proxy profile the credential belongs to, e.g. "capp_01HX...".

    - `id: optional string`

      Unique identifier for the activity e.g. 'activity_abcd1234'

    - `authorization_basis: optional object or null`

      How the actor was authorized to update this credential.

      - `slack_channel_id: string`

        The Slack channel the credential's agent proxy profile is bound to, e.g. "C01ABC...".

      - `slack_enterprise_id: string`

        The Slack Enterprise Grid organization containing the workspace, e.g. "E01ABC...". Empty when the workspace does not belong to an Enterprise Grid organization.

      - `slack_team_id: string`

        The Slack workspace the credential's agent proxy profile is bound to, e.g. "T01ABC...".

      - `via_entitlement_leg: boolean`

        True when the actor's permission came from a custom role assigned in Roles & permissions. False when it came from a built-in Owner or Admin role.

      - `via_full_manage: boolean`

        True when the actor held the organization-wide Claude Tag management permission. False when the actor was instead authorized for the Slack channel identified below, either via the per-channel `claude_tag_channel:manage` permission or, when `via_account_assignment` is true, via a direct channel-manager assignment.

      - `granting_role_ids: optional array of string`

        The tagged IDs of the custom roles that granted the actor the per-channel `claude_tag_channel:manage` permission, e.g. "rbac_role_01HX...". Empty when `via_full_manage` is true (the actor was authorized by the organization-wide permission, so no per-channel role grant was evaluated) and when `via_account_assignment` is true (no role stands behind a direct assignment).

      - `via_account_assignment: optional boolean or null`

        True when the actor was authorized because an owner or admin assigned them directly as a manager of the Slack channel identified below (see ccr_channel_manager_added), rather than through a permission held via a role. When true, `via_full_manage` and `via_entitlement_leg` are false and `granting_role_ids` is empty. Absent on events recorded before direct channel-manager assignments existed; treat absence as false.

    - `created_at: optional string`

      When this activity occurred.

      format: date-time

    - `host_constraint: optional array of string`

      The host name patterns the credential may be sent to after the update, e.g. "api.example.com" or "*.example.com". Populated only when the update changed them. At most 100 entries are included; host_constraint_truncated indicates when the configured set is larger.

    - `organization_id: optional string or null`

      Organization ID this activity is associated with

    - `organization_uuid: optional string or null`

      Organization UUID where the activity occurred. Null when the activity is not tied to an organization (for example, login and logout events or calls to the Compliance API).

    - `updated_fields: optional array of string`

      Names of the settings included in the update: "display_name", "host_constraint".

  - `CcrAgentProxyDestinationCreated object`

    An agent proxy destination was created: a server to which a rule can send a session's allowed outbound requests in place of the host each request names.

    - `type: optional "ccr_agent_proxy_destination_created"`

      default: ccr_agent_proxy_destination_created

    - `actor: APIActor or UserActor or UnauthenticatedUserActor or 9 more`

      - `APIActor object`

        - `type: optional "api_actor"`

          default: api_actor

        - `api_key_id: string`

        - `ip_address: string`

        - `user_agent: string`

      - `UserActor object`

        - `type: optional "user_actor"`

          default: user_actor

        - `email_address: string`

          format: email

        - `ip_address: string`

        - `user_agent: string`

        - `user_id: string`

      - `UnauthenticatedUserActor object`

        - `type: optional "unauthenticated_user_actor"`

          default: unauthenticated_user_actor

        - `ip_address: string`

        - `user_agent: string`

        - `unauthenticated_email_address: optional string or null`

          format: email

      - `AnthropicActor object`

        - `type: optional "anthropic_actor"`

          default: anthropic_actor

        - `email_address: optional string or null`

          format: email

      - `SystemActor object`

        Automated background processing performed by Anthropic systems, acting
        without a user or customer credential.

        - `type: optional "system_actor"`

          default: system_actor

        - `service: optional string or null`

          Name of the automated process that performed the action, when known.

      - `AgentActor object`

        An agent acting under its own identity rather than a user's.

        - `type: optional "agent_actor"`

          default: agent_actor

        - `agent_id: string`

          The agent's ID, such as "cagt_01HX...".

      - `AdminAPIKeyActor object`

        - `type: optional "admin_api_key_actor"`

          default: admin_api_key_actor

        - `admin_api_key_id: string`

        - `ip_address: string`

        - `user_agent: string`

      - `ServiceAccountActor object`

        - `type: optional "service_account_actor"`

          default: service_account_actor

        - `ip_address: string`

        - `service_account_id: string`

        - `user_agent: string`

      - `ScimDirectorySyncActor object`

        - `type: optional "scim_directory_sync_actor"`

          default: scim_directory_sync_actor

        - `directory_id: string`

        - `workos_event_id: string`

        - `idp_connection_type: optional string or null`

      - `FederatedIdentityActor object`

        A federated external workload authenticated via a verified OIDC token.

        Carries the verified issuer, subject, and audience claims from the
        presented JWT.

        - `type: optional "federated_identity_actor"`

          default: federated_identity_actor

        - `issuer: string`

        - `subject: string`

        - `audience: optional array of string`

        - `ip_address: optional string or null`

        - `user_agent: optional string or null`

      - `FederatedActor object`

        An external identity asserted by a trusted provider — a cloud-provider
        gateway or a customer-registered federation issuer — acting without an
        Anthropic-provisioned account or service account.

        - `type: optional "federated_actor"`

          default: federated_actor

        - `provider: Aws or Azure or Gcp or Oidc`

          - `Aws object`

            Asserting party: the AWS account the organization is bound to.

            - `type: optional "aws"`

              default: aws

            - `account_id: string`

            - `signed_principal: string`

              The AWS-signed ARN of the IAM principal that requested the token.

          - `Azure object`

            Asserting party: the Azure subscription the organization is bound to.

            - `type: optional "azure"`

              default: azure

            - `subscription_id: string`

          - `Gcp object`

            Asserting party: the GCP project the organization is bound to.

            - `type: optional "gcp"`

              default: gcp

            - `project_number: string`

          - `Oidc object`

            Asserting party: a customer-registered OIDC federation issuer.

            - `type: optional "oidc"`

              default: oidc

            - `issuer: optional string or null`

              The federation issuer's URL. Null when the presented credential failed verification.

        - `ip_address: optional string or null`

        - `subject: optional string or null`

          The provider's verified identifier for the caller; its form depends on the provider.

        - `user_agent: optional string or null`

      - `AttestedDeviceActor object`

        An attested mobile device authenticated via Apple App Attest.

        - `type: optional "attested_device_actor"`

          default: attested_device_actor

        - `external_client_id: string`

        - `kid_hash: string`

        - `ip_address: optional string or null`

        - `user_agent: optional string or null`

    - `custom_ca_configured: boolean`

      Whether a certificate authority bundle is configured on the destination for checking its server certificate.

    - `destination_id: string`

      The destination that was created, e.g. "apd_01HX...".

    - `profile_id: string`

      The agent proxy profile the destination belongs to, e.g. "capp_01HX...".

    - `id: optional string`

      Unique identifier for the activity e.g. 'activity_abcd1234'

    - `client_tls_credential_id: optional string or null`

      The managed credential presented as the client certificate when connecting to the destination, e.g. "apc_01HX..."; unset when none is presented.

    - `created_at: optional string`

      When this activity occurred.

      format: date-time

    - `organization_id: optional string or null`

      Organization ID this activity is associated with

    - `organization_uuid: optional string or null`

      Organization UUID where the activity occurred. Null when the activity is not tied to an organization (for example, login and logout events or calls to the Compliance API).

  - `CcrAgentProxyDestinationDeleted object`

    An agent proxy destination was deleted.

    - `type: optional "ccr_agent_proxy_destination_deleted"`

      default: ccr_agent_proxy_destination_deleted

    - `actor: APIActor or UserActor or UnauthenticatedUserActor or 9 more`

      - `APIActor object`

        - `type: optional "api_actor"`

          default: api_actor

        - `api_key_id: string`

        - `ip_address: string`

        - `user_agent: string`

      - `UserActor object`

        - `type: optional "user_actor"`

          default: user_actor

        - `email_address: string`

          format: email

        - `ip_address: string`

        - `user_agent: string`

        - `user_id: string`

      - `UnauthenticatedUserActor object`

        - `type: optional "unauthenticated_user_actor"`

          default: unauthenticated_user_actor

        - `ip_address: string`

        - `user_agent: string`

        - `unauthenticated_email_address: optional string or null`

          format: email

      - `AnthropicActor object`

        - `type: optional "anthropic_actor"`

          default: anthropic_actor

        - `email_address: optional string or null`

          format: email

      - `SystemActor object`

        Automated background processing performed by Anthropic systems, acting
        without a user or customer credential.

        - `type: optional "system_actor"`

          default: system_actor

        - `service: optional string or null`

          Name of the automated process that performed the action, when known.

      - `AgentActor object`

        An agent acting under its own identity rather than a user's.

        - `type: optional "agent_actor"`

          default: agent_actor

        - `agent_id: string`

          The agent's ID, such as "cagt_01HX...".

      - `AdminAPIKeyActor object`

        - `type: optional "admin_api_key_actor"`

          default: admin_api_key_actor

        - `admin_api_key_id: string`

        - `ip_address: string`

        - `user_agent: string`

      - `ServiceAccountActor object`

        - `type: optional "service_account_actor"`

          default: service_account_actor

        - `ip_address: string`

        - `service_account_id: string`

        - `user_agent: string`

      - `ScimDirectorySyncActor object`

        - `type: optional "scim_directory_sync_actor"`

          default: scim_directory_sync_actor

        - `directory_id: string`

        - `workos_event_id: string`

        - `idp_connection_type: optional string or null`

      - `FederatedIdentityActor object`

        A federated external workload authenticated via a verified OIDC token.

        Carries the verified issuer, subject, and audience claims from the
        presented JWT.

        - `type: optional "federated_identity_actor"`

          default: federated_identity_actor

        - `issuer: string`

        - `subject: string`

        - `audience: optional array of string`

        - `ip_address: optional string or null`

        - `user_agent: optional string or null`

      - `FederatedActor object`

        An external identity asserted by a trusted provider — a cloud-provider
        gateway or a customer-registered federation issuer — acting without an
        Anthropic-provisioned account or service account.

        - `type: optional "federated_actor"`

          default: federated_actor

        - `provider: Aws or Azure or Gcp or Oidc`

          - `Aws object`

            Asserting party: the AWS account the organization is bound to.

            - `type: optional "aws"`

              default: aws

            - `account_id: string`

            - `signed_principal: string`

              The AWS-signed ARN of the IAM principal that requested the token.

          - `Azure object`

            Asserting party: the Azure subscription the organization is bound to.

            - `type: optional "azure"`

              default: azure

            - `subscription_id: string`

          - `Gcp object`

            Asserting party: the GCP project the organization is bound to.

            - `type: optional "gcp"`

              default: gcp

            - `project_number: string`

          - `Oidc object`

            Asserting party: a customer-registered OIDC federation issuer.

            - `type: optional "oidc"`

              default: oidc

            - `issuer: optional string or null`

              The federation issuer's URL. Null when the presented credential failed verification.

        - `ip_address: optional string or null`

        - `subject: optional string or null`

          The provider's verified identifier for the caller; its form depends on the provider.

        - `user_agent: optional string or null`

      - `AttestedDeviceActor object`

        An attested mobile device authenticated via Apple App Attest.

        - `type: optional "attested_device_actor"`

          default: attested_device_actor

        - `external_client_id: string`

        - `kid_hash: string`

        - `ip_address: optional string or null`

        - `user_agent: optional string or null`

    - `deleted_with_profile: boolean`

      True when this deletion happened as part of deleting the whole profile (profile_id names the deleted profile). At most one of deleted_with_profile / cascade_trigger_credential_id is set; both unset means a direct DeleteAgentProxyDestination call.

    - `destination_id: string`

      The destination that was deleted, e.g. "apd_01HX...".

    - `profile_id: string`

      The agent proxy profile the destination belonged to, e.g. "capp_01HX...".

    - `id: optional string`

      Unique identifier for the activity e.g. 'activity_abcd1234'

    - `cascade_trigger_credential_id: optional string or null`

      Set when this deletion was triggered by a cascading DeleteAgentProxyCredential (the destination's client_tls_credential was the deleted credential). Unset for a direct DeleteAgentProxyDestination call and for the profile-delete cascade (see deleted_with_profile).

    - `created_at: optional string`

      When this activity occurred.

      format: date-time

    - `organization_id: optional string or null`

      Organization ID this activity is associated with

    - `organization_uuid: optional string or null`

      Organization UUID where the activity occurred. Null when the activity is not tied to an organization (for example, login and logout events or calls to the Compliance API).

  - `CcrAgentProxyNetworkEventsListed object`

    A Claude Code network activity export was accessed for the given hour.

    - `type: optional "ccr_agent_proxy_network_events_listed"`

      default: ccr_agent_proxy_network_events_listed

    - `actor: APIActor or UserActor or UnauthenticatedUserActor or 9 more`

      - `APIActor object`

        - `type: optional "api_actor"`

          default: api_actor

        - `api_key_id: string`

        - `ip_address: string`

        - `user_agent: string`

      - `UserActor object`

        - `type: optional "user_actor"`

          default: user_actor

        - `email_address: string`

          format: email

        - `ip_address: string`

        - `user_agent: string`

        - `user_id: string`

      - `UnauthenticatedUserActor object`

        - `type: optional "unauthenticated_user_actor"`

          default: unauthenticated_user_actor

        - `ip_address: string`

        - `user_agent: string`

        - `unauthenticated_email_address: optional string or null`

          format: email

      - `AnthropicActor object`

        - `type: optional "anthropic_actor"`

          default: anthropic_actor

        - `email_address: optional string or null`

          format: email

      - `SystemActor object`

        Automated background processing performed by Anthropic systems, acting
        without a user or customer credential.

        - `type: optional "system_actor"`

          default: system_actor

        - `service: optional string or null`

          Name of the automated process that performed the action, when known.

      - `AgentActor object`

        An agent acting under its own identity rather than a user's.

        - `type: optional "agent_actor"`

          default: agent_actor

        - `agent_id: string`

          The agent's ID, such as "cagt_01HX...".

      - `AdminAPIKeyActor object`

        - `type: optional "admin_api_key_actor"`

          default: admin_api_key_actor

        - `admin_api_key_id: string`

        - `ip_address: string`

        - `user_agent: string`

      - `ServiceAccountActor object`

        - `type: optional "service_account_actor"`

          default: service_account_actor

        - `ip_address: string`

        - `service_account_id: string`

        - `user_agent: string`

      - `ScimDirectorySyncActor object`

        - `type: optional "scim_directory_sync_actor"`

          default: scim_directory_sync_actor

        - `directory_id: string`

        - `workos_event_id: string`

        - `idp_connection_type: optional string or null`

      - `FederatedIdentityActor object`

        A federated external workload authenticated via a verified OIDC token.

        Carries the verified issuer, subject, and audience claims from the
        presented JWT.

        - `type: optional "federated_identity_actor"`

          default: federated_identity_actor

        - `issuer: string`

        - `subject: string`

        - `audience: optional array of string`

        - `ip_address: optional string or null`

        - `user_agent: optional string or null`

      - `FederatedActor object`

        An external identity asserted by a trusted provider — a cloud-provider
        gateway or a customer-registered federation issuer — acting without an
        Anthropic-provisioned account or service account.

        - `type: optional "federated_actor"`

          default: federated_actor

        - `provider: Aws or Azure or Gcp or Oidc`

          - `Aws object`

            Asserting party: the AWS account the organization is bound to.

            - `type: optional "aws"`

              default: aws

            - `account_id: string`

            - `signed_principal: string`

              The AWS-signed ARN of the IAM principal that requested the token.

          - `Azure object`

            Asserting party: the Azure subscription the organization is bound to.

            - `type: optional "azure"`

              default: azure

            - `subscription_id: string`

          - `Gcp object`

            Asserting party: the GCP project the organization is bound to.

            - `type: optional "gcp"`

              default: gcp

            - `project_number: string`

          - `Oidc object`

            Asserting party: a customer-registered OIDC federation issuer.

            - `type: optional "oidc"`

              default: oidc

            - `issuer: optional string or null`

              The federation issuer's URL. Null when the presented credential failed verification.

        - `ip_address: optional string or null`

        - `subject: optional string or null`

          The provider's verified identifier for the caller; its form depends on the provider.

        - `user_agent: optional string or null`

      - `AttestedDeviceActor object`

        An attested mobile device authenticated via Apple App Attest.

        - `type: optional "attested_device_actor"`

          default: attested_device_actor

        - `external_client_id: string`

        - `kid_hash: string`

        - `ip_address: optional string or null`

        - `user_agent: optional string or null`

    - `failed: boolean`

      True when the export request did not complete successfully.

    - `id: optional string`

      Unique identifier for the activity e.g. 'activity_abcd1234'

    - `created_at: optional string`

      When this activity occurred.

      format: date-time

    - `hour: optional string or null`

      The UTC hour that was exported.

      format: date-time

    - `organization_id: optional string or null`

      Organization ID this activity is associated with

    - `organization_uuid: optional string or null`

      Organization UUID where the activity occurred. Null when the activity is not tied to an organization (for example, login and logout events or calls to the Compliance API).

  - `CcrAgentProxyProfileBound object`

    A Claude Code agent proxy profile was bound to a scope, applying its policy to Claude Code sessions in that scope.

    - `type: optional "ccr_agent_proxy_profile_bound"`

      default: ccr_agent_proxy_profile_bound

    - `actor: APIActor or UserActor or UnauthenticatedUserActor or 9 more`

      - `APIActor object`

        - `type: optional "api_actor"`

          default: api_actor

        - `api_key_id: string`

        - `ip_address: string`

        - `user_agent: string`

      - `UserActor object`

        - `type: optional "user_actor"`

          default: user_actor

        - `email_address: string`

          format: email

        - `ip_address: string`

        - `user_agent: string`

        - `user_id: string`

      - `UnauthenticatedUserActor object`

        - `type: optional "unauthenticated_user_actor"`

          default: unauthenticated_user_actor

        - `ip_address: string`

        - `user_agent: string`

        - `unauthenticated_email_address: optional string or null`

          format: email

      - `AnthropicActor object`

        - `type: optional "anthropic_actor"`

          default: anthropic_actor

        - `email_address: optional string or null`

          format: email

      - `SystemActor object`

        Automated background processing performed by Anthropic systems, acting
        without a user or customer credential.

        - `type: optional "system_actor"`

          default: system_actor

        - `service: optional string or null`

          Name of the automated process that performed the action, when known.

      - `AgentActor object`

        An agent acting under its own identity rather than a user's.

        - `type: optional "agent_actor"`

          default: agent_actor

        - `agent_id: string`

          The agent's ID, such as "cagt_01HX...".

      - `AdminAPIKeyActor object`

        - `type: optional "admin_api_key_actor"`

          default: admin_api_key_actor

        - `admin_api_key_id: string`

        - `ip_address: string`

        - `user_agent: string`

      - `ServiceAccountActor object`

        - `type: optional "service_account_actor"`

          default: service_account_actor

        - `ip_address: string`

        - `service_account_id: string`

        - `user_agent: string`

      - `ScimDirectorySyncActor object`

        - `type: optional "scim_directory_sync_actor"`

          default: scim_directory_sync_actor

        - `directory_id: string`

        - `workos_event_id: string`

        - `idp_connection_type: optional string or null`

      - `FederatedIdentityActor object`

        A federated external workload authenticated via a verified OIDC token.

        Carries the verified issuer, subject, and audience claims from the
        presented JWT.

        - `type: optional "federated_identity_actor"`

          default: federated_identity_actor

        - `issuer: string`

        - `subject: string`

        - `audience: optional array of string`

        - `ip_address: optional string or null`

        - `user_agent: optional string or null`

      - `FederatedActor object`

        An external identity asserted by a trusted provider — a cloud-provider
        gateway or a customer-registered federation issuer — acting without an
        Anthropic-provisioned account or service account.

        - `type: optional "federated_actor"`

          default: federated_actor

        - `provider: Aws or Azure or Gcp or Oidc`

          - `Aws object`

            Asserting party: the AWS account the organization is bound to.

            - `type: optional "aws"`

              default: aws

            - `account_id: string`

            - `signed_principal: string`

              The AWS-signed ARN of the IAM principal that requested the token.

          - `Azure object`

            Asserting party: the Azure subscription the organization is bound to.

            - `type: optional "azure"`

              default: azure

            - `subscription_id: string`

          - `Gcp object`

            Asserting party: the GCP project the organization is bound to.

            - `type: optional "gcp"`

              default: gcp

            - `project_number: string`

          - `Oidc object`

            Asserting party: a customer-registered OIDC federation issuer.

            - `type: optional "oidc"`

              default: oidc

            - `issuer: optional string or null`

              The federation issuer's URL. Null when the presented credential failed verification.

        - `ip_address: optional string or null`

        - `subject: optional string or null`

          The provider's verified identifier for the caller; its form depends on the provider.

        - `user_agent: optional string or null`

      - `AttestedDeviceActor object`

        An attested mobile device authenticated via Apple App Attest.

        - `type: optional "attested_device_actor"`

          default: attested_device_actor

        - `external_client_id: string`

        - `kid_hash: string`

        - `ip_address: optional string or null`

        - `user_agent: optional string or null`

    - `profile_id: string`

      The profile that was bound, e.g. "capp_01HX...".

    - `scope_id: string`

      The identifier of the scope the profile was bound to.

    - `scope_kind: string`

      The kind of scope the profile was bound to: "organization", "environment", "account", or "agent".

    - `id: optional string`

      Unique identifier for the activity e.g. 'activity_abcd1234'

    - `created_at: optional string`

      When this activity occurred.

      format: date-time

    - `organization_id: optional string or null`

      Organization ID this activity is associated with

    - `organization_uuid: optional string or null`

      Organization UUID where the activity occurred. Null when the activity is not tied to an organization (for example, login and logout events or calls to the Compliance API).

  - `CcrAgentProxyProfileCreated object`

    A Claude Code agent proxy profile was created. Agent proxy profiles are named, reusable bundles of access policy that administrators bind to parts of the organization.

    - `type: optional "ccr_agent_proxy_profile_created"`

      default: ccr_agent_proxy_profile_created

    - `actor: APIActor or UserActor or UnauthenticatedUserActor or 9 more`

      - `APIActor object`

        - `type: optional "api_actor"`

          default: api_actor

        - `api_key_id: string`

        - `ip_address: string`

        - `user_agent: string`

      - `UserActor object`

        - `type: optional "user_actor"`

          default: user_actor

        - `email_address: string`

          format: email

        - `ip_address: string`

        - `user_agent: string`

        - `user_id: string`

      - `UnauthenticatedUserActor object`

        - `type: optional "unauthenticated_user_actor"`

          default: unauthenticated_user_actor

        - `ip_address: string`

        - `user_agent: string`

        - `unauthenticated_email_address: optional string or null`

          format: email

      - `AnthropicActor object`

        - `type: optional "anthropic_actor"`

          default: anthropic_actor

        - `email_address: optional string or null`

          format: email

      - `SystemActor object`

        Automated background processing performed by Anthropic systems, acting
        without a user or customer credential.

        - `type: optional "system_actor"`

          default: system_actor

        - `service: optional string or null`

          Name of the automated process that performed the action, when known.

      - `AgentActor object`

        An agent acting under its own identity rather than a user's.

        - `type: optional "agent_actor"`

          default: agent_actor

        - `agent_id: string`

          The agent's ID, such as "cagt_01HX...".

      - `AdminAPIKeyActor object`

        - `type: optional "admin_api_key_actor"`

          default: admin_api_key_actor

        - `admin_api_key_id: string`

        - `ip_address: string`

        - `user_agent: string`

      - `ServiceAccountActor object`

        - `type: optional "service_account_actor"`

          default: service_account_actor

        - `ip_address: string`

        - `service_account_id: string`

        - `user_agent: string`

      - `ScimDirectorySyncActor object`

        - `type: optional "scim_directory_sync_actor"`

          default: scim_directory_sync_actor

        - `directory_id: string`

        - `workos_event_id: string`

        - `idp_connection_type: optional string or null`

      - `FederatedIdentityActor object`

        A federated external workload authenticated via a verified OIDC token.

        Carries the verified issuer, subject, and audience claims from the
        presented JWT.

        - `type: optional "federated_identity_actor"`

          default: federated_identity_actor

        - `issuer: string`

        - `subject: string`

        - `audience: optional array of string`

        - `ip_address: optional string or null`

        - `user_agent: optional string or null`

      - `FederatedActor object`

        An external identity asserted by a trusted provider — a cloud-provider
        gateway or a customer-registered federation issuer — acting without an
        Anthropic-provisioned account or service account.

        - `type: optional "federated_actor"`

          default: federated_actor

        - `provider: Aws or Azure or Gcp or Oidc`

          - `Aws object`

            Asserting party: the AWS account the organization is bound to.

            - `type: optional "aws"`

              default: aws

            - `account_id: string`

            - `signed_principal: string`

              The AWS-signed ARN of the IAM principal that requested the token.

          - `Azure object`

            Asserting party: the Azure subscription the organization is bound to.

            - `type: optional "azure"`

              default: azure

            - `subscription_id: string`

          - `Gcp object`

            Asserting party: the GCP project the organization is bound to.

            - `type: optional "gcp"`

              default: gcp

            - `project_number: string`

          - `Oidc object`

            Asserting party: a customer-registered OIDC federation issuer.

            - `type: optional "oidc"`

              default: oidc

            - `issuer: optional string or null`

              The federation issuer's URL. Null when the presented credential failed verification.

        - `ip_address: optional string or null`

        - `subject: optional string or null`

          The provider's verified identifier for the caller; its form depends on the provider.

        - `user_agent: optional string or null`

      - `AttestedDeviceActor object`

        An attested mobile device authenticated via Apple App Attest.

        - `type: optional "attested_device_actor"`

          default: attested_device_actor

        - `external_client_id: string`

        - `kid_hash: string`

        - `ip_address: optional string or null`

        - `user_agent: optional string or null`

    - `display_name: string`

      The profile's display name at creation time.

    - `profile_id: string`

      The profile that was created, e.g. "capp_01HX...".

    - `slug: string`

      The profile's URL-safe identifier, unique within the organization.

    - `id: optional string`

      Unique identifier for the activity e.g. 'activity_abcd1234'

    - `created_at: optional string`

      When this activity occurred.

      format: date-time

    - `github_access: optional array of object`

      The GitHub repository access the profile grants, one entry per GitHub App installation. Empty when the profile grants no GitHub access.

      - `access_mode: string`

        How repository access is granted: "none" (no access), "list" (exactly the repositories in repos, plus those in read_only_repo_ids for reading only), or "all" — a legacy value for policies created before per-repository grants were required; it can no longer be assigned.

      - `github_installation_id: number`

        The GitHub App installation the access applies to.

      - `repo_count: number`

        The total number of repositories the profile can read and write to, including any omitted from repos.

      - `repos_truncated: boolean`

        Whether repos was capped and omits some of the granted repositories.

      - `ghe_configuration_id: optional number or null`

        The GitHub host configuration this installation belongs to. Distinguishes installations with the same numeric installation ID across github.com and GitHub Enterprise Server hosts. Absent for github.com installations.

      - `read_only_repo_count: optional number or null`

        The total number of repositories the profile can read but not write to. Not included when there are none.

      - `read_only_repo_ids: optional array of number`

        The numeric GitHub repository IDs the profile can read but not write to. They are not in repos, repo_ids or repo_count. At most 100 IDs are included; read_only_repo_count is the full number.

      - `repo_ids: optional array of number`

        The numeric GitHub repository IDs the profile can read and write to, in the same order as repos (and subject to the same 100-entry cap). These IDs are the authoritative identity of the granted repositories — access is enforced against them, not against the display names in repos.

      - `repos: optional array of string`

        Repository names (owner/name) the profile can read and write to, populated when access_mode is "list". Names are display-only labels resolved when the event was recorded and may lag a repository rename; the entries in repo_ids are the authoritative identity of the granted repositories. A repository whose name is unavailable is listed as its numeric GitHub repository ID instead. At most 100 entries are included; repos_truncated indicates when the granted set is larger.

    - `organization_id: optional string or null`

      Organization ID this activity is associated with

    - `organization_uuid: optional string or null`

      Organization UUID where the activity occurred. Null when the activity is not tied to an organization (for example, login and logout events or calls to the Compliance API).

  - `CcrAgentProxyProfileDeleted object`

    A Claude Code agent proxy profile was deleted, removing its policy from everything it was bound to.

    - `type: optional "ccr_agent_proxy_profile_deleted"`

      default: ccr_agent_proxy_profile_deleted

    - `actor: APIActor or UserActor or UnauthenticatedUserActor or 9 more`

      - `APIActor object`

        - `type: optional "api_actor"`

          default: api_actor

        - `api_key_id: string`

        - `ip_address: string`

        - `user_agent: string`

      - `UserActor object`

        - `type: optional "user_actor"`

          default: user_actor

        - `email_address: string`

          format: email

        - `ip_address: string`

        - `user_agent: string`

        - `user_id: string`

      - `UnauthenticatedUserActor object`

        - `type: optional "unauthenticated_user_actor"`

          default: unauthenticated_user_actor

        - `ip_address: string`

        - `user_agent: string`

        - `unauthenticated_email_address: optional string or null`

          format: email

      - `AnthropicActor object`

        - `type: optional "anthropic_actor"`

          default: anthropic_actor

        - `email_address: optional string or null`

          format: email

      - `SystemActor object`

        Automated background processing performed by Anthropic systems, acting
        without a user or customer credential.

        - `type: optional "system_actor"`

          default: system_actor

        - `service: optional string or null`

          Name of the automated process that performed the action, when known.

      - `AgentActor object`

        An agent acting under its own identity rather than a user's.

        - `type: optional "agent_actor"`

          default: agent_actor

        - `agent_id: string`

          The agent's ID, such as "cagt_01HX...".

      - `AdminAPIKeyActor object`

        - `type: optional "admin_api_key_actor"`

          default: admin_api_key_actor

        - `admin_api_key_id: string`

        - `ip_address: string`

        - `user_agent: string`

      - `ServiceAccountActor object`

        - `type: optional "service_account_actor"`

          default: service_account_actor

        - `ip_address: string`

        - `service_account_id: string`

        - `user_agent: string`

      - `ScimDirectorySyncActor object`

        - `type: optional "scim_directory_sync_actor"`

          default: scim_directory_sync_actor

        - `directory_id: string`

        - `workos_event_id: string`

        - `idp_connection_type: optional string or null`

      - `FederatedIdentityActor object`

        A federated external workload authenticated via a verified OIDC token.

        Carries the verified issuer, subject, and audience claims from the
        presented JWT.

        - `type: optional "federated_identity_actor"`

          default: federated_identity_actor

        - `issuer: string`

        - `subject: string`

        - `audience: optional array of string`

        - `ip_address: optional string or null`

        - `user_agent: optional string or null`

      - `FederatedActor object`

        An external identity asserted by a trusted provider — a cloud-provider
        gateway or a customer-registered federation issuer — acting without an
        Anthropic-provisioned account or service account.

        - `type: optional "federated_actor"`

          default: federated_actor

        - `provider: Aws or Azure or Gcp or Oidc`

          - `Aws object`

            Asserting party: the AWS account the organization is bound to.

            - `type: optional "aws"`

              default: aws

            - `account_id: string`

            - `signed_principal: string`

              The AWS-signed ARN of the IAM principal that requested the token.

          - `Azure object`

            Asserting party: the Azure subscription the organization is bound to.

            - `type: optional "azure"`

              default: azure

            - `subscription_id: string`

          - `Gcp object`

            Asserting party: the GCP project the organization is bound to.

            - `type: optional "gcp"`

              default: gcp

            - `project_number: string`

          - `Oidc object`

            Asserting party: a customer-registered OIDC federation issuer.

            - `type: optional "oidc"`

              default: oidc

            - `issuer: optional string or null`

              The federation issuer's URL. Null when the presented credential failed verification.

        - `ip_address: optional string or null`

        - `subject: optional string or null`

          The provider's verified identifier for the caller; its form depends on the provider.

        - `user_agent: optional string or null`

      - `AttestedDeviceActor object`

        An attested mobile device authenticated via Apple App Attest.

        - `type: optional "attested_device_actor"`

          default: attested_device_actor

        - `external_client_id: string`

        - `kid_hash: string`

        - `ip_address: optional string or null`

        - `user_agent: optional string or null`

    - `deleted_credential_count: number`

      Number of credentials deleted together with the profile — deleting a profile also deletes the credentials attached to it. Each deleted credential additionally emits its own ccr_agent_proxy_credential_deleted activity, at most 100 per profile deletion. Best-effort: when deleted_credentials_unknown is true the count could not be determined and 0 here does not mean the profile had no credentials.

    - `deleted_credentials_unknown: boolean`

      Whether the number of credentials deleted with the profile could not be determined. When true, deleted_credential_count is 0 and no per-credential deletion activities were emitted, even though the deletion may have destroyed credentials.

    - `deleted_destination_count: number`

      Number of destinations deleted together with the profile. Each deleted destination additionally emits its own ccr_agent_proxy_destination_deleted activity with deleted_with_profile set, at most 100 per profile deletion. Best-effort: when deleted_destinations_unknown is true the count could not be determined and 0 here does not mean the profile had no destinations.

    - `deleted_destinations_unknown: boolean`

      Whether the number of destinations deleted with the profile could not be determined. Same semantics as deleted_credentials_unknown.

    - `deleted_rule_count: number`

      Number of rules deleted together with the profile. Each deleted rule additionally emits its own ccr_agent_proxy_rule_deleted activity with deleted_with_profile set, at most 100 per profile deletion. Best-effort: when deleted_rules_unknown is true the count could not be determined and 0 here does not mean the profile had no rules.

    - `deleted_rules_unknown: boolean`

      Whether the number of rules deleted with the profile could not be determined. Same semantics as deleted_credentials_unknown.

    - `profile_id: string`

      The profile that was deleted, e.g. "capp_01HX...".

    - `id: optional string`

      Unique identifier for the activity e.g. 'activity_abcd1234'

    - `created_at: optional string`

      When this activity occurred.

      format: date-time

    - `organization_id: optional string or null`

      Organization ID this activity is associated with

    - `organization_uuid: optional string or null`

      Organization UUID where the activity occurred. Null when the activity is not tied to an organization (for example, login and logout events or calls to the Compliance API).

  - `CcrAgentProxyProfileUnbound object`

    A Claude Code agent proxy profile was unbound from a scope, removing its policy from Claude Code sessions in that scope.

    - `type: optional "ccr_agent_proxy_profile_unbound"`

      default: ccr_agent_proxy_profile_unbound

    - `actor: APIActor or UserActor or UnauthenticatedUserActor or 9 more`

      - `APIActor object`

        - `type: optional "api_actor"`

          default: api_actor

        - `api_key_id: string`

        - `ip_address: string`

        - `user_agent: string`

      - `UserActor object`

        - `type: optional "user_actor"`

          default: user_actor

        - `email_address: string`

          format: email

        - `ip_address: string`

        - `user_agent: string`

        - `user_id: string`

      - `UnauthenticatedUserActor object`

        - `type: optional "unauthenticated_user_actor"`

          default: unauthenticated_user_actor

        - `ip_address: string`

        - `user_agent: string`

        - `unauthenticated_email_address: optional string or null`

          format: email

      - `AnthropicActor object`

        - `type: optional "anthropic_actor"`

          default: anthropic_actor

        - `email_address: optional string or null`

          format: email

      - `SystemActor object`

        Automated background processing performed by Anthropic systems, acting
        without a user or customer credential.

        - `type: optional "system_actor"`

          default: system_actor

        - `service: optional string or null`

          Name of the automated process that performed the action, when known.

      - `AgentActor object`

        An agent acting under its own identity rather than a user's.

        - `type: optional "agent_actor"`

          default: agent_actor

        - `agent_id: string`

          The agent's ID, such as "cagt_01HX...".

      - `AdminAPIKeyActor object`

        - `type: optional "admin_api_key_actor"`

          default: admin_api_key_actor

        - `admin_api_key_id: string`

        - `ip_address: string`

        - `user_agent: string`

      - `ServiceAccountActor object`

        - `type: optional "service_account_actor"`

          default: service_account_actor

        - `ip_address: string`

        - `service_account_id: string`

        - `user_agent: string`

      - `ScimDirectorySyncActor object`

        - `type: optional "scim_directory_sync_actor"`

          default: scim_directory_sync_actor

        - `directory_id: string`

        - `workos_event_id: string`

        - `idp_connection_type: optional string or null`

      - `FederatedIdentityActor object`

        A federated external workload authenticated via a verified OIDC token.

        Carries the verified issuer, subject, and audience claims from the
        presented JWT.

        - `type: optional "federated_identity_actor"`

          default: federated_identity_actor

        - `issuer: string`

        - `subject: string`

        - `audience: optional array of string`

        - `ip_address: optional string or null`

        - `user_agent: optional string or null`

      - `FederatedActor object`

        An external identity asserted by a trusted provider — a cloud-provider
        gateway or a customer-registered federation issuer — acting without an
        Anthropic-provisioned account or service account.

        - `type: optional "federated_actor"`

          default: federated_actor

        - `provider: Aws or Azure or Gcp or Oidc`

          - `Aws object`

            Asserting party: the AWS account the organization is bound to.

            - `type: optional "aws"`

              default: aws

            - `account_id: string`

            - `signed_principal: string`

              The AWS-signed ARN of the IAM principal that requested the token.

          - `Azure object`

            Asserting party: the Azure subscription the organization is bound to.

            - `type: optional "azure"`

              default: azure

            - `subscription_id: string`

          - `Gcp object`

            Asserting party: the GCP project the organization is bound to.

            - `type: optional "gcp"`

              default: gcp

            - `project_number: string`

          - `Oidc object`

            Asserting party: a customer-registered OIDC federation issuer.

            - `type: optional "oidc"`

              default: oidc

            - `issuer: optional string or null`

              The federation issuer's URL. Null when the presented credential failed verification.

        - `ip_address: optional string or null`

        - `subject: optional string or null`

          The provider's verified identifier for the caller; its form depends on the provider.

        - `user_agent: optional string or null`

      - `AttestedDeviceActor object`

        An attested mobile device authenticated via Apple App Attest.

        - `type: optional "attested_device_actor"`

          default: attested_device_actor

        - `external_client_id: string`

        - `kid_hash: string`

        - `ip_address: optional string or null`

        - `user_agent: optional string or null`

    - `profile_id: string`

      The profile that was unbound, e.g. "capp_01HX...".

    - `scope_id: string`

      The identifier of the scope the profile was unbound from.

    - `scope_kind: string`

      The kind of scope the profile was unbound from: "organization", "environment", "account", or "agent".

    - `id: optional string`

      Unique identifier for the activity e.g. 'activity_abcd1234'

    - `created_at: optional string`

      When this activity occurred.

      format: date-time

    - `organization_id: optional string or null`

      Organization ID this activity is associated with

    - `organization_uuid: optional string or null`

      Organization UUID where the activity occurred. Null when the activity is not tied to an organization (for example, login and logout events or calls to the Compliance API).

  - `CcrAgentProxyProfileUpdated object`

    A Claude Code agent proxy profile's configuration was updated.

    - `type: optional "ccr_agent_proxy_profile_updated"`

      default: ccr_agent_proxy_profile_updated

    - `actor: APIActor or UserActor or UnauthenticatedUserActor or 9 more`

      - `APIActor object`

        - `type: optional "api_actor"`

          default: api_actor

        - `api_key_id: string`

        - `ip_address: string`

        - `user_agent: string`

      - `UserActor object`

        - `type: optional "user_actor"`

          default: user_actor

        - `email_address: string`

          format: email

        - `ip_address: string`

        - `user_agent: string`

        - `user_id: string`

      - `UnauthenticatedUserActor object`

        - `type: optional "unauthenticated_user_actor"`

          default: unauthenticated_user_actor

        - `ip_address: string`

        - `user_agent: string`

        - `unauthenticated_email_address: optional string or null`

          format: email

      - `AnthropicActor object`

        - `type: optional "anthropic_actor"`

          default: anthropic_actor

        - `email_address: optional string or null`

          format: email

      - `SystemActor object`

        Automated background processing performed by Anthropic systems, acting
        without a user or customer credential.

        - `type: optional "system_actor"`

          default: system_actor

        - `service: optional string or null`

          Name of the automated process that performed the action, when known.

      - `AgentActor object`

        An agent acting under its own identity rather than a user's.

        - `type: optional "agent_actor"`

          default: agent_actor

        - `agent_id: string`

          The agent's ID, such as "cagt_01HX...".

      - `AdminAPIKeyActor object`

        - `type: optional "admin_api_key_actor"`

          default: admin_api_key_actor

        - `admin_api_key_id: string`

        - `ip_address: string`

        - `user_agent: string`

      - `ServiceAccountActor object`

        - `type: optional "service_account_actor"`

          default: service_account_actor

        - `ip_address: string`

        - `service_account_id: string`

        - `user_agent: string`

      - `ScimDirectorySyncActor object`

        - `type: optional "scim_directory_sync_actor"`

          default: scim_directory_sync_actor

        - `directory_id: string`

        - `workos_event_id: string`

        - `idp_connection_type: optional string or null`

      - `FederatedIdentityActor object`

        A federated external workload authenticated via a verified OIDC token.

        Carries the verified issuer, subject, and audience claims from the
        presented JWT.

        - `type: optional "federated_identity_actor"`

          default: federated_identity_actor

        - `issuer: string`

        - `subject: string`

        - `audience: optional array of string`

        - `ip_address: optional string or null`

        - `user_agent: optional string or null`

      - `FederatedActor object`

        An external identity asserted by a trusted provider — a cloud-provider
        gateway or a customer-registered federation issuer — acting without an
        Anthropic-provisioned account or service account.

        - `type: optional "federated_actor"`

          default: federated_actor

        - `provider: Aws or Azure or Gcp or Oidc`

          - `Aws object`

            Asserting party: the AWS account the organization is bound to.

            - `type: optional "aws"`

              default: aws

            - `account_id: string`

            - `signed_principal: string`

              The AWS-signed ARN of the IAM principal that requested the token.

          - `Azure object`

            Asserting party: the Azure subscription the organization is bound to.

            - `type: optional "azure"`

              default: azure

            - `subscription_id: string`

          - `Gcp object`

            Asserting party: the GCP project the organization is bound to.

            - `type: optional "gcp"`

              default: gcp

            - `project_number: string`

          - `Oidc object`

            Asserting party: a customer-registered OIDC federation issuer.

            - `type: optional "oidc"`

              default: oidc

            - `issuer: optional string or null`

              The federation issuer's URL. Null when the presented credential failed verification.

        - `ip_address: optional string or null`

        - `subject: optional string or null`

          The provider's verified identifier for the caller; its form depends on the provider.

        - `user_agent: optional string or null`

      - `AttestedDeviceActor object`

        An attested mobile device authenticated via Apple App Attest.

        - `type: optional "attested_device_actor"`

          default: attested_device_actor

        - `external_client_id: string`

        - `kid_hash: string`

        - `ip_address: optional string or null`

        - `user_agent: optional string or null`

    - `profile_id: string`

      The profile that was updated, e.g. "capp_01HX...".

    - `id: optional string`

      Unique identifier for the activity e.g. 'activity_abcd1234'

    - `created_at: optional string`

      When this activity occurred.

      format: date-time

    - `github_access_changes: optional array of object`

      How the profile's GitHub repository access changed, one entry per GitHub App installation whose access changed. Empty when the update did not change GitHub access.

      - `access_mode: string`

        How repository access is granted after the change: "none" (no access), "list" (access is restricted to an explicit repository list — repos_added/repos_removed carry this change's delta and repo_count the post-change total), or "all" — a legacy value for policies created before per-repository grants were required; it can no longer be assigned.

      - `github_installation_id: number`

        The GitHub App installation the change applies to.

      - `repo_count: number`

        The total number of repositories the profile can read and write to after the change.

      - `repos_truncated: boolean`

        Whether repos_added or repos_removed was capped and omits some of the changed repositories.

      - `ghe_configuration_id: optional number or null`

        The GitHub host configuration this installation belongs to. Distinguishes installations with the same numeric installation ID across github.com and GitHub Enterprise Server hosts. Absent for github.com installations.

      - `previous_access_mode: optional string or null`

        How repository access was granted before the change. Present only when the access mode changed.

      - `read_only_repo_count: optional number or null`

        The total number of repositories the profile can read but not write to after the change. Not included when there were none before or after the change, or when the number is not known.

      - `read_only_repo_ids_added: optional array of number`

        The numeric GitHub repository IDs that became read-only: the profile can now read them but not write to them. A repository it could write to before is also in repo_ids_removed, unless the access mode was "all". At most 100 IDs are included; read_only_repo_ids_truncated indicates when more changed.

      - `read_only_repo_ids_removed: optional array of number`

        The numeric GitHub repository IDs that are no longer read-only: the profile can now write to them, or can no longer read them. At most 100 IDs are included. Empty when read_only_repo_count is not included.

      - `read_only_repo_ids_truncated: optional boolean or null`

        Whether read_only_repo_ids_added or read_only_repo_ids_removed was capped and omits some of the changed repositories. Not included when read_only_repo_count is not.

      - `repo_ids_added: optional array of number`

        The numeric GitHub repository IDs of the added repositories, in the same order as repos_added (and subject to the same 100-entry cap). These IDs are the authoritative identity of the added repositories — access is enforced against them, not against the display names in repos_added.

      - `repo_ids_removed: optional array of number`

        The numeric GitHub repository IDs of the removed repositories, in the same order as repos_removed (and subject to the same 100-entry cap). These IDs are the authoritative identity of the removed repositories.

      - `repos_added: optional array of string`

        Repository names (owner/name) the profile can now read and write to. Names are display-only labels resolved when the event was recorded and may lag a repository rename; the entries in repo_ids_added are the authoritative identity of the added repositories. A repository whose name is unavailable is listed as its numeric GitHub repository ID instead. At most 100 entries are included; repos_truncated indicates when more were added. Empty when the change involves "all" access, which grants every repository regardless of any explicit list.

      - `repos_removed: optional array of string`

        Repository names (owner/name) the profile can no longer write to. Same rendering, cap, and "all" handling as repos_added; repo_ids_removed carries the authoritative identity of the removed repositories.

    - `organization_id: optional string or null`

      Organization ID this activity is associated with

    - `organization_uuid: optional string or null`

      Organization UUID where the activity occurred. Null when the activity is not tied to an organization (for example, login and logout events or calls to the Compliance API).

    - `plugin_ids_added: optional array of string`

      The plugins the update added to the profile, e.g. "plugin_01HX...", in sorted order. At most 100 entries are included; plugin_ids_incomplete indicates when the list may be incomplete. Empty when the update added no plugin. May also be empty for an organization that uses customer-managed encryption keys, or if that is not known.

    - `plugin_ids_incomplete: optional boolean or null`

      Whether plugin_ids_added or plugin_ids_removed may omit some of the changed plugins: a list was capped, a changed entry was not a plugin identifier, plugins were added automatically when a credential was connected, what changed could not be determined, or both lists were left empty because the organization uses customer-managed encryption keys or that is not known. False when the update did not set the profile's plugins. Events recorded before these fields existed do not include it.

    - `plugin_ids_removed: optional array of string`

      The plugins the update removed from the profile. Same order, cap, and empty cases as plugin_ids_added.

    - `updated_fields: optional array of string`

      Names of the configuration fields included in the update, e.g. "display_name", "github_installation_permissions".

  - `CcrAgentProxyProvisioningCredentialRejected object`

    An organization owner rejected a credential that a teammate submitted via an agent proxy provisioning link: the credential and its disabled rule were deleted and the link was revoked. The actor is the owner; the submitter is recorded for attribution.

    - `type: optional "ccr_agent_proxy_provisioning_credential_rejected"`

      default: ccr_agent_proxy_provisioning_credential_rejected

    - `actor: APIActor or UserActor or UnauthenticatedUserActor or 9 more`

      - `APIActor object`

        - `type: optional "api_actor"`

          default: api_actor

        - `api_key_id: string`

        - `ip_address: string`

        - `user_agent: string`

      - `UserActor object`

        - `type: optional "user_actor"`

          default: user_actor

        - `email_address: string`

          format: email

        - `ip_address: string`

        - `user_agent: string`

        - `user_id: string`

      - `UnauthenticatedUserActor object`

        - `type: optional "unauthenticated_user_actor"`

          default: unauthenticated_user_actor

        - `ip_address: string`

        - `user_agent: string`

        - `unauthenticated_email_address: optional string or null`

          format: email

      - `AnthropicActor object`

        - `type: optional "anthropic_actor"`

          default: anthropic_actor

        - `email_address: optional string or null`

          format: email

      - `SystemActor object`

        Automated background processing performed by Anthropic systems, acting
        without a user or customer credential.

        - `type: optional "system_actor"`

          default: system_actor

        - `service: optional string or null`

          Name of the automated process that performed the action, when known.

      - `AgentActor object`

        An agent acting under its own identity rather than a user's.

        - `type: optional "agent_actor"`

          default: agent_actor

        - `agent_id: string`

          The agent's ID, such as "cagt_01HX...".

      - `AdminAPIKeyActor object`

        - `type: optional "admin_api_key_actor"`

          default: admin_api_key_actor

        - `admin_api_key_id: string`

        - `ip_address: string`

        - `user_agent: string`

      - `ServiceAccountActor object`

        - `type: optional "service_account_actor"`

          default: service_account_actor

        - `ip_address: string`

        - `service_account_id: string`

        - `user_agent: string`

      - `ScimDirectorySyncActor object`

        - `type: optional "scim_directory_sync_actor"`

          default: scim_directory_sync_actor

        - `directory_id: string`

        - `workos_event_id: string`

        - `idp_connection_type: optional string or null`

      - `FederatedIdentityActor object`

        A federated external workload authenticated via a verified OIDC token.

        Carries the verified issuer, subject, and audience claims from the
        presented JWT.

        - `type: optional "federated_identity_actor"`

          default: federated_identity_actor

        - `issuer: string`

        - `subject: string`

        - `audience: optional array of string`

        - `ip_address: optional string or null`

        - `user_agent: optional string or null`

      - `FederatedActor object`

        An external identity asserted by a trusted provider — a cloud-provider
        gateway or a customer-registered federation issuer — acting without an
        Anthropic-provisioned account or service account.

        - `type: optional "federated_actor"`

          default: federated_actor

        - `provider: Aws or Azure or Gcp or Oidc`

          - `Aws object`

            Asserting party: the AWS account the organization is bound to.

            - `type: optional "aws"`

              default: aws

            - `account_id: string`

            - `signed_principal: string`

              The AWS-signed ARN of the IAM principal that requested the token.

          - `Azure object`

            Asserting party: the Azure subscription the organization is bound to.

            - `type: optional "azure"`

              default: azure

            - `subscription_id: string`

          - `Gcp object`

            Asserting party: the GCP project the organization is bound to.

            - `type: optional "gcp"`

              default: gcp

            - `project_number: string`

          - `Oidc object`

            Asserting party: a customer-registered OIDC federation issuer.

            - `type: optional "oidc"`

              default: oidc

            - `issuer: optional string or null`

              The federation issuer's URL. Null when the presented credential failed verification.

        - `ip_address: optional string or null`

        - `subject: optional string or null`

          The provider's verified identifier for the caller; its form depends on the provider.

        - `user_agent: optional string or null`

      - `AttestedDeviceActor object`

        An attested mobile device authenticated via Apple App Attest.

        - `type: optional "attested_device_actor"`

          default: attested_device_actor

        - `external_client_id: string`

        - `kid_hash: string`

        - `ip_address: optional string or null`

        - `user_agent: optional string or null`

    - `credential_id: string`

      The credential the member submitted, e.g. "apc_01HX...".

    - `link_id: string`

      The provisioning link's identifier.

    - `profile_id: string`

      The agent proxy profile the credential lived in, e.g. "capp_01HX...".

    - `rule_id: string`

      The disabled rule that was deleted alongside the credential, e.g. "apr_01HX...".

    - `submitted_by_user_id: string`

      The tagged account ID of the user who originally submitted the credential, e.g. "user_01HX...".

    - `id: optional string`

      Unique identifier for the activity e.g. 'activity_abcd1234'

    - `created_at: optional string`

      When this activity occurred.

      format: date-time

    - `organization_id: optional string or null`

      Organization ID this activity is associated with

    - `organization_uuid: optional string or null`

      Organization UUID where the activity occurred. Null when the activity is not tied to an organization (for example, login and logout events or calls to the Compliance API).

  - `CcrAgentProxyProvisioningLinkEnabled object`

    An organization owner enabled a credential that a teammate submitted via an agent proxy provisioning link: the disabled rule created at submission was switched to enforce, so the credential now takes traffic. The actor is the owner; the submitter is the actor on the prior ccr_agent_proxy_provisioning_link_submitted event.

    - `type: optional "ccr_agent_proxy_provisioning_link_enabled"`

      default: ccr_agent_proxy_provisioning_link_enabled

    - `actor: APIActor or UserActor or UnauthenticatedUserActor or 9 more`

      - `APIActor object`

        - `type: optional "api_actor"`

          default: api_actor

        - `api_key_id: string`

        - `ip_address: string`

        - `user_agent: string`

      - `UserActor object`

        - `type: optional "user_actor"`

          default: user_actor

        - `email_address: string`

          format: email

        - `ip_address: string`

        - `user_agent: string`

        - `user_id: string`

      - `UnauthenticatedUserActor object`

        - `type: optional "unauthenticated_user_actor"`

          default: unauthenticated_user_actor

        - `ip_address: string`

        - `user_agent: string`

        - `unauthenticated_email_address: optional string or null`

          format: email

      - `AnthropicActor object`

        - `type: optional "anthropic_actor"`

          default: anthropic_actor

        - `email_address: optional string or null`

          format: email

      - `SystemActor object`

        Automated background processing performed by Anthropic systems, acting
        without a user or customer credential.

        - `type: optional "system_actor"`

          default: system_actor

        - `service: optional string or null`

          Name of the automated process that performed the action, when known.

      - `AgentActor object`

        An agent acting under its own identity rather than a user's.

        - `type: optional "agent_actor"`

          default: agent_actor

        - `agent_id: string`

          The agent's ID, such as "cagt_01HX...".

      - `AdminAPIKeyActor object`

        - `type: optional "admin_api_key_actor"`

          default: admin_api_key_actor

        - `admin_api_key_id: string`

        - `ip_address: string`

        - `user_agent: string`

      - `ServiceAccountActor object`

        - `type: optional "service_account_actor"`

          default: service_account_actor

        - `ip_address: string`

        - `service_account_id: string`

        - `user_agent: string`

      - `ScimDirectorySyncActor object`

        - `type: optional "scim_directory_sync_actor"`

          default: scim_directory_sync_actor

        - `directory_id: string`

        - `workos_event_id: string`

        - `idp_connection_type: optional string or null`

      - `FederatedIdentityActor object`

        A federated external workload authenticated via a verified OIDC token.

        Carries the verified issuer, subject, and audience claims from the
        presented JWT.

        - `type: optional "federated_identity_actor"`

          default: federated_identity_actor

        - `issuer: string`

        - `subject: string`

        - `audience: optional array of string`

        - `ip_address: optional string or null`

        - `user_agent: optional string or null`

      - `FederatedActor object`

        An external identity asserted by a trusted provider — a cloud-provider
        gateway or a customer-registered federation issuer — acting without an
        Anthropic-provisioned account or service account.

        - `type: optional "federated_actor"`

          default: federated_actor

        - `provider: Aws or Azure or Gcp or Oidc`

          - `Aws object`

            Asserting party: the AWS account the organization is bound to.

            - `type: optional "aws"`

              default: aws

            - `account_id: string`

            - `signed_principal: string`

              The AWS-signed ARN of the IAM principal that requested the token.

          - `Azure object`

            Asserting party: the Azure subscription the organization is bound to.

            - `type: optional "azure"`

              default: azure

            - `subscription_id: string`

          - `Gcp object`

            Asserting party: the GCP project the organization is bound to.

            - `type: optional "gcp"`

              default: gcp

            - `project_number: string`

          - `Oidc object`

            Asserting party: a customer-registered OIDC federation issuer.

            - `type: optional "oidc"`

              default: oidc

            - `issuer: optional string or null`

              The federation issuer's URL. Null when the presented credential failed verification.

        - `ip_address: optional string or null`

        - `subject: optional string or null`

          The provider's verified identifier for the caller; its form depends on the provider.

        - `user_agent: optional string or null`

      - `AttestedDeviceActor object`

        An attested mobile device authenticated via Apple App Attest.

        - `type: optional "attested_device_actor"`

          default: attested_device_actor

        - `external_client_id: string`

        - `kid_hash: string`

        - `ip_address: optional string or null`

        - `user_agent: optional string or null`

    - `credential_id: string`

      The credential the member submitted, e.g. "apc_01HX...".

    - `link_id: string`

      The provisioning link's identifier.

    - `profile_id: string`

      The agent proxy profile the credential lives in, e.g. "capp_01HX...".

    - `rule_id: string`

      The rule that was flipped to enforce, e.g. "apr_01HX...".

    - `id: optional string`

      Unique identifier for the activity e.g. 'activity_abcd1234'

    - `created_at: optional string`

      When this activity occurred.

      format: date-time

    - `organization_id: optional string or null`

      Organization ID this activity is associated with

    - `organization_uuid: optional string or null`

      Organization UUID where the activity occurred. Null when the activity is not tied to an organization (for example, login and logout events or calls to the Compliance API).

  - `CcrAgentProxyProvisioningLinkGenerated object`

    An organization owner generated a one-time agent proxy credential provisioning link so a teammate can submit a credential into the target agent proxy profile without holding the owner role.

    - `type: optional "ccr_agent_proxy_provisioning_link_generated"`

      default: ccr_agent_proxy_provisioning_link_generated

    - `actor: APIActor or UserActor or UnauthenticatedUserActor or 9 more`

      - `APIActor object`

        - `type: optional "api_actor"`

          default: api_actor

        - `api_key_id: string`

        - `ip_address: string`

        - `user_agent: string`

      - `UserActor object`

        - `type: optional "user_actor"`

          default: user_actor

        - `email_address: string`

          format: email

        - `ip_address: string`

        - `user_agent: string`

        - `user_id: string`

      - `UnauthenticatedUserActor object`

        - `type: optional "unauthenticated_user_actor"`

          default: unauthenticated_user_actor

        - `ip_address: string`

        - `user_agent: string`

        - `unauthenticated_email_address: optional string or null`

          format: email

      - `AnthropicActor object`

        - `type: optional "anthropic_actor"`

          default: anthropic_actor

        - `email_address: optional string or null`

          format: email

      - `SystemActor object`

        Automated background processing performed by Anthropic systems, acting
        without a user or customer credential.

        - `type: optional "system_actor"`

          default: system_actor

        - `service: optional string or null`

          Name of the automated process that performed the action, when known.

      - `AgentActor object`

        An agent acting under its own identity rather than a user's.

        - `type: optional "agent_actor"`

          default: agent_actor

        - `agent_id: string`

          The agent's ID, such as "cagt_01HX...".

      - `AdminAPIKeyActor object`

        - `type: optional "admin_api_key_actor"`

          default: admin_api_key_actor

        - `admin_api_key_id: string`

        - `ip_address: string`

        - `user_agent: string`

      - `ServiceAccountActor object`

        - `type: optional "service_account_actor"`

          default: service_account_actor

        - `ip_address: string`

        - `service_account_id: string`

        - `user_agent: string`

      - `ScimDirectorySyncActor object`

        - `type: optional "scim_directory_sync_actor"`

          default: scim_directory_sync_actor

        - `directory_id: string`

        - `workos_event_id: string`

        - `idp_connection_type: optional string or null`

      - `FederatedIdentityActor object`

        A federated external workload authenticated via a verified OIDC token.

        Carries the verified issuer, subject, and audience claims from the
        presented JWT.

        - `type: optional "federated_identity_actor"`

          default: federated_identity_actor

        - `issuer: string`

        - `subject: string`

        - `audience: optional array of string`

        - `ip_address: optional string or null`

        - `user_agent: optional string or null`

      - `FederatedActor object`

        An external identity asserted by a trusted provider — a cloud-provider
        gateway or a customer-registered federation issuer — acting without an
        Anthropic-provisioned account or service account.

        - `type: optional "federated_actor"`

          default: federated_actor

        - `provider: Aws or Azure or Gcp or Oidc`

          - `Aws object`

            Asserting party: the AWS account the organization is bound to.

            - `type: optional "aws"`

              default: aws

            - `account_id: string`

            - `signed_principal: string`

              The AWS-signed ARN of the IAM principal that requested the token.

          - `Azure object`

            Asserting party: the Azure subscription the organization is bound to.

            - `type: optional "azure"`

              default: azure

            - `subscription_id: string`

          - `Gcp object`

            Asserting party: the GCP project the organization is bound to.

            - `type: optional "gcp"`

              default: gcp

            - `project_number: string`

          - `Oidc object`

            Asserting party: a customer-registered OIDC federation issuer.

            - `type: optional "oidc"`

              default: oidc

            - `issuer: optional string or null`

              The federation issuer's URL. Null when the presented credential failed verification.

        - `ip_address: optional string or null`

        - `subject: optional string or null`

          The provider's verified identifier for the caller; its form depends on the provider.

        - `user_agent: optional string or null`

      - `AttestedDeviceActor object`

        An attested mobile device authenticated via Apple App Attest.

        - `type: optional "attested_device_actor"`

          default: attested_device_actor

        - `external_client_id: string`

        - `kid_hash: string`

        - `ip_address: optional string or null`

        - `user_agent: optional string or null`

    - `link_id: string`

      The provisioning link's identifier. Correlation only; redemption requires an org-member session, so this is not a bearer credential.

    - `profile_id: string`

      The agent proxy profile the submitted credential will be created in, e.g. "capp_01HX...".

    - `id: optional string`

      Unique identifier for the activity e.g. 'activity_abcd1234'

    - `created_at: optional string`

      When this activity occurred.

      format: date-time

    - `organization_id: optional string or null`

      Organization ID this activity is associated with

    - `organization_uuid: optional string or null`

      Organization UUID where the activity occurred. Null when the activity is not tied to an organization (for example, login and logout events or calls to the Compliance API).

  - `CcrAgentProxyProvisioningLinkRevoked object`

    An organization owner revoked an unfilled agent proxy provisioning link.

    - `type: optional "ccr_agent_proxy_provisioning_link_revoked"`

      default: ccr_agent_proxy_provisioning_link_revoked

    - `actor: APIActor or UserActor or UnauthenticatedUserActor or 9 more`

      - `APIActor object`

        - `type: optional "api_actor"`

          default: api_actor

        - `api_key_id: string`

        - `ip_address: string`

        - `user_agent: string`

      - `UserActor object`

        - `type: optional "user_actor"`

          default: user_actor

        - `email_address: string`

          format: email

        - `ip_address: string`

        - `user_agent: string`

        - `user_id: string`

      - `UnauthenticatedUserActor object`

        - `type: optional "unauthenticated_user_actor"`

          default: unauthenticated_user_actor

        - `ip_address: string`

        - `user_agent: string`

        - `unauthenticated_email_address: optional string or null`

          format: email

      - `AnthropicActor object`

        - `type: optional "anthropic_actor"`

          default: anthropic_actor

        - `email_address: optional string or null`

          format: email

      - `SystemActor object`

        Automated background processing performed by Anthropic systems, acting
        without a user or customer credential.

        - `type: optional "system_actor"`

          default: system_actor

        - `service: optional string or null`

          Name of the automated process that performed the action, when known.

      - `AgentActor object`

        An agent acting under its own identity rather than a user's.

        - `type: optional "agent_actor"`

          default: agent_actor

        - `agent_id: string`

          The agent's ID, such as "cagt_01HX...".

      - `AdminAPIKeyActor object`

        - `type: optional "admin_api_key_actor"`

          default: admin_api_key_actor

        - `admin_api_key_id: string`

        - `ip_address: string`

        - `user_agent: string`

      - `ServiceAccountActor object`

        - `type: optional "service_account_actor"`

          default: service_account_actor

        - `ip_address: string`

        - `service_account_id: string`

        - `user_agent: string`

      - `ScimDirectorySyncActor object`

        - `type: optional "scim_directory_sync_actor"`

          default: scim_directory_sync_actor

        - `directory_id: string`

        - `workos_event_id: string`

        - `idp_connection_type: optional string or null`

      - `FederatedIdentityActor object`

        A federated external workload authenticated via a verified OIDC token.

        Carries the verified issuer, subject, and audience claims from the
        presented JWT.

        - `type: optional "federated_identity_actor"`

          default: federated_identity_actor

        - `issuer: string`

        - `subject: string`

        - `audience: optional array of string`

        - `ip_address: optional string or null`

        - `user_agent: optional string or null`

      - `FederatedActor object`

        An external identity asserted by a trusted provider — a cloud-provider
        gateway or a customer-registered federation issuer — acting without an
        Anthropic-provisioned account or service account.

        - `type: optional "federated_actor"`

          default: federated_actor

        - `provider: Aws or Azure or Gcp or Oidc`

          - `Aws object`

            Asserting party: the AWS account the organization is bound to.

            - `type: optional "aws"`

              default: aws

            - `account_id: string`

            - `signed_principal: string`

              The AWS-signed ARN of the IAM principal that requested the token.

          - `Azure object`

            Asserting party: the Azure subscription the organization is bound to.

            - `type: optional "azure"`

              default: azure

            - `subscription_id: string`

          - `Gcp object`

            Asserting party: the GCP project the organization is bound to.

            - `type: optional "gcp"`

              default: gcp

            - `project_number: string`

          - `Oidc object`

            Asserting party: a customer-registered OIDC federation issuer.

            - `type: optional "oidc"`

              default: oidc

            - `issuer: optional string or null`

              The federation issuer's URL. Null when the presented credential failed verification.

        - `ip_address: optional string or null`

        - `subject: optional string or null`

          The provider's verified identifier for the caller; its form depends on the provider.

        - `user_agent: optional string or null`

      - `AttestedDeviceActor object`

        An attested mobile device authenticated via Apple App Attest.

        - `type: optional "attested_device_actor"`

          default: attested_device_actor

        - `external_client_id: string`

        - `kid_hash: string`

        - `ip_address: optional string or null`

        - `user_agent: optional string or null`

    - `link_id: string`

      The provisioning link's identifier.

    - `profile_id: string`

      The agent proxy profile the link targeted, e.g. "capp_01HX...".

    - `id: optional string`

      Unique identifier for the activity e.g. 'activity_abcd1234'

    - `created_at: optional string`

      When this activity occurred.

      format: date-time

    - `organization_id: optional string or null`

      Organization ID this activity is associated with

    - `organization_uuid: optional string or null`

      Organization UUID where the activity occurred. Null when the activity is not tied to an organization (for example, login and logout events or calls to the Compliance API).

  - `CcrAgentProxyProvisioningLinkSubmitted object`

    A teammate submitted a credential via an agent proxy provisioning link. The credential and a disabled rule are created; the credential takes traffic only after an organization owner enables the submitted credential. This event records the link-mediated lifecycle; the credential itself additionally emits ccr_agent_proxy_credential_created.

    - `type: optional "ccr_agent_proxy_provisioning_link_submitted"`

      default: ccr_agent_proxy_provisioning_link_submitted

    - `actor: APIActor or UserActor or UnauthenticatedUserActor or 9 more`

      - `APIActor object`

        - `type: optional "api_actor"`

          default: api_actor

        - `api_key_id: string`

        - `ip_address: string`

        - `user_agent: string`

      - `UserActor object`

        - `type: optional "user_actor"`

          default: user_actor

        - `email_address: string`

          format: email

        - `ip_address: string`

        - `user_agent: string`

        - `user_id: string`

      - `UnauthenticatedUserActor object`

        - `type: optional "unauthenticated_user_actor"`

          default: unauthenticated_user_actor

        - `ip_address: string`

        - `user_agent: string`

        - `unauthenticated_email_address: optional string or null`

          format: email

      - `AnthropicActor object`

        - `type: optional "anthropic_actor"`

          default: anthropic_actor

        - `email_address: optional string or null`

          format: email

      - `SystemActor object`

        Automated background processing performed by Anthropic systems, acting
        without a user or customer credential.

        - `type: optional "system_actor"`

          default: system_actor

        - `service: optional string or null`

          Name of the automated process that performed the action, when known.

      - `AgentActor object`

        An agent acting under its own identity rather than a user's.

        - `type: optional "agent_actor"`

          default: agent_actor

        - `agent_id: string`

          The agent's ID, such as "cagt_01HX...".

      - `AdminAPIKeyActor object`

        - `type: optional "admin_api_key_actor"`

          default: admin_api_key_actor

        - `admin_api_key_id: string`

        - `ip_address: string`

        - `user_agent: string`

      - `ServiceAccountActor object`

        - `type: optional "service_account_actor"`

          default: service_account_actor

        - `ip_address: string`

        - `service_account_id: string`

        - `user_agent: string`

      - `ScimDirectorySyncActor object`

        - `type: optional "scim_directory_sync_actor"`

          default: scim_directory_sync_actor

        - `directory_id: string`

        - `workos_event_id: string`

        - `idp_connection_type: optional string or null`

      - `FederatedIdentityActor object`

        A federated external workload authenticated via a verified OIDC token.

        Carries the verified issuer, subject, and audience claims from the
        presented JWT.

        - `type: optional "federated_identity_actor"`

          default: federated_identity_actor

        - `issuer: string`

        - `subject: string`

        - `audience: optional array of string`

        - `ip_address: optional string or null`

        - `user_agent: optional string or null`

      - `FederatedActor object`

        An external identity asserted by a trusted provider — a cloud-provider
        gateway or a customer-registered federation issuer — acting without an
        Anthropic-provisioned account or service account.

        - `type: optional "federated_actor"`

          default: federated_actor

        - `provider: Aws or Azure or Gcp or Oidc`

          - `Aws object`

            Asserting party: the AWS account the organization is bound to.

            - `type: optional "aws"`

              default: aws

            - `account_id: string`

            - `signed_principal: string`

              The AWS-signed ARN of the IAM principal that requested the token.

          - `Azure object`

            Asserting party: the Azure subscription the organization is bound to.

            - `type: optional "azure"`

              default: azure

            - `subscription_id: string`

          - `Gcp object`

            Asserting party: the GCP project the organization is bound to.

            - `type: optional "gcp"`

              default: gcp

            - `project_number: string`

          - `Oidc object`

            Asserting party: a customer-registered OIDC federation issuer.

            - `type: optional "oidc"`

              default: oidc

            - `issuer: optional string or null`

              The federation issuer's URL. Null when the presented credential failed verification.

        - `ip_address: optional string or null`

        - `subject: optional string or null`

          The provider's verified identifier for the caller; its form depends on the provider.

        - `user_agent: optional string or null`

      - `AttestedDeviceActor object`

        An attested mobile device authenticated via Apple App Attest.

        - `type: optional "attested_device_actor"`

          default: attested_device_actor

        - `external_client_id: string`

        - `kid_hash: string`

        - `ip_address: optional string or null`

        - `user_agent: optional string or null`

    - `credential_id: string`

      The credential that was created, e.g. "apc_01HX...".

    - `credential_type: string`

      The kind of credential, e.g. "bearer" or "basic".

    - `link_id: string`

      The provisioning link's identifier.

    - `profile_id: string`

      The agent proxy profile the credential was created in, e.g. "capp_01HX...".

    - `id: optional string`

      Unique identifier for the activity e.g. 'activity_abcd1234'

    - `created_at: optional string`

      When this activity occurred.

      format: date-time

    - `host_constraint: optional array of string`

      The host name patterns the credential may be sent to.

    - `organization_id: optional string or null`

      Organization ID this activity is associated with

    - `organization_uuid: optional string or null`

      Organization UUID where the activity occurred. Null when the activity is not tied to an organization (for example, login and logout events or calls to the Compliance API).

  - `CcrAgentProxyRuleCreated object`

    An agent proxy rule was created. A rule decides what happens to a session's outbound requests that match it.

    - `type: optional "ccr_agent_proxy_rule_created"`

      default: ccr_agent_proxy_rule_created

    - `action: "allow" or "deny" or "require_approval" or "unspecified"`

      What the rule does with a matching request.

      - `"allow"`

      - `"deny"`

      - `"require_approval"`

      - `"unspecified"`

    - `actor: APIActor or UserActor or UnauthenticatedUserActor or 9 more`

      - `APIActor object`

        - `type: optional "api_actor"`

          default: api_actor

        - `api_key_id: string`

        - `ip_address: string`

        - `user_agent: string`

      - `UserActor object`

        - `type: optional "user_actor"`

          default: user_actor

        - `email_address: string`

          format: email

        - `ip_address: string`

        - `user_agent: string`

        - `user_id: string`

      - `UnauthenticatedUserActor object`

        - `type: optional "unauthenticated_user_actor"`

          default: unauthenticated_user_actor

        - `ip_address: string`

        - `user_agent: string`

        - `unauthenticated_email_address: optional string or null`

          format: email

      - `AnthropicActor object`

        - `type: optional "anthropic_actor"`

          default: anthropic_actor

        - `email_address: optional string or null`

          format: email

      - `SystemActor object`

        Automated background processing performed by Anthropic systems, acting
        without a user or customer credential.

        - `type: optional "system_actor"`

          default: system_actor

        - `service: optional string or null`

          Name of the automated process that performed the action, when known.

      - `AgentActor object`

        An agent acting under its own identity rather than a user's.

        - `type: optional "agent_actor"`

          default: agent_actor

        - `agent_id: string`

          The agent's ID, such as "cagt_01HX...".

      - `AdminAPIKeyActor object`

        - `type: optional "admin_api_key_actor"`

          default: admin_api_key_actor

        - `admin_api_key_id: string`

        - `ip_address: string`

        - `user_agent: string`

      - `ServiceAccountActor object`

        - `type: optional "service_account_actor"`

          default: service_account_actor

        - `ip_address: string`

        - `service_account_id: string`

        - `user_agent: string`

      - `ScimDirectorySyncActor object`

        - `type: optional "scim_directory_sync_actor"`

          default: scim_directory_sync_actor

        - `directory_id: string`

        - `workos_event_id: string`

        - `idp_connection_type: optional string or null`

      - `FederatedIdentityActor object`

        A federated external workload authenticated via a verified OIDC token.

        Carries the verified issuer, subject, and audience claims from the
        presented JWT.

        - `type: optional "federated_identity_actor"`

          default: federated_identity_actor

        - `issuer: string`

        - `subject: string`

        - `audience: optional array of string`

        - `ip_address: optional string or null`

        - `user_agent: optional string or null`

      - `FederatedActor object`

        An external identity asserted by a trusted provider — a cloud-provider
        gateway or a customer-registered federation issuer — acting without an
        Anthropic-provisioned account or service account.

        - `type: optional "federated_actor"`

          default: federated_actor

        - `provider: Aws or Azure or Gcp or Oidc`

          - `Aws object`

            Asserting party: the AWS account the organization is bound to.

            - `type: optional "aws"`

              default: aws

            - `account_id: string`

            - `signed_principal: string`

              The AWS-signed ARN of the IAM principal that requested the token.

          - `Azure object`

            Asserting party: the Azure subscription the organization is bound to.

            - `type: optional "azure"`

              default: azure

            - `subscription_id: string`

          - `Gcp object`

            Asserting party: the GCP project the organization is bound to.

            - `type: optional "gcp"`

              default: gcp

            - `project_number: string`

          - `Oidc object`

            Asserting party: a customer-registered OIDC federation issuer.

            - `type: optional "oidc"`

              default: oidc

            - `issuer: optional string or null`

              The federation issuer's URL. Null when the presented credential failed verification.

        - `ip_address: optional string or null`

        - `subject: optional string or null`

          The provider's verified identifier for the caller; its form depends on the provider.

        - `user_agent: optional string or null`

      - `AttestedDeviceActor object`

        An attested mobile device authenticated via Apple App Attest.

        - `type: optional "attested_device_actor"`

          default: attested_device_actor

        - `external_client_id: string`

        - `kid_hash: string`

        - `ip_address: optional string or null`

        - `user_agent: optional string or null`

    - `has_condition: boolean`

      Whether the rule carries a custom condition expression that further narrows the requests it matches beyond the host name patterns, ports, methods and paths.

    - `hosts_truncated: boolean`

      Whether hosts was capped and omits some of the configured host name patterns.

    - `injects_credential: boolean`

      Whether the rule adds a managed credential to the requests it allows.

    - `mode: "disabled" or "enforce" or "shadow" or "unspecified"`

      Whether the rule is enforced, only observed, or switched off.

      - `"disabled"`

      - `"enforce"`

      - `"shadow"`

      - `"unspecified"`

    - `path_pattern_count: number`

      How many request path patterns (prefixes or regular expressions) narrow the requests the rule matches; 0 when the rule matches every path.

    - `ports_truncated: boolean`

      Whether ports was capped and omits some of the configured ports.

    - `priority: number`

      Where the rule is evaluated among the profile's rules: a lower number is evaluated first, and the first matching rule decides the request.

    - `profile_id: string`

      The agent proxy profile the rule belongs to, e.g. "capp_01HX...".

    - `protocol: "http" or "mysql" or "postgres" or 3 more`

      The kind of connection the rule applies to.

      - `"http"`

      - `"mysql"`

      - `"postgres"`

      - `"ssh"`

      - `"tcp"`

      - `"unspecified"`

    - `rule_id: string`

      The rule that was created, e.g. "apr_01HX...".

    - `id: optional string`

      Unique identifier for the activity e.g. 'activity_abcd1234'

    - `created_at: optional string`

      When this activity occurred.

      format: date-time

    - `hosts: optional array of string`

      The host name patterns the rule matches, in canonical form (lowercase, internationalized names in their ASCII encoding), e.g. "api.example.com" or "*.example.com". At most 100 entries are included; hosts_truncated indicates when the configured set is larger.

    - `injected_credential_id: optional string or null`

      The managed credential the rule adds to the requests it allows, e.g. "apc_01HX...". Unset when the rule adds none.

    - `methods: optional array of string`

      The HTTP methods the rule matches, e.g. `GET`. Empty when the rule matches every method.

    - `mutation_kinds: optional array of "inject_credential" or "route_to" or "set_header" or 2 more`

      The kinds of change the rule makes to the requests it allows, each listed once.

      - `"inject_credential"`

      - `"route_to"`

      - `"set_header"`

      - `"strip_header"`

      - `"unspecified"`

    - `organization_id: optional string or null`

      Organization ID this activity is associated with

    - `organization_uuid: optional string or null`

      Organization UUID where the activity occurred. Null when the activity is not tied to an organization (for example, login and logout events or calls to the Compliance API).

    - `ports: optional array of number`

      The TCP ports the rule matches, e.g. 443. At most 100 entries are included; ports_truncated indicates when the configured set is larger.

    - `route_to_destination_id: optional string or null`

      The configured destination the rule sends allowed requests to instead of the host they name, e.g. "apd_01HX...". Unset when the rule reroutes nothing.

  - `CcrAgentProxyRuleDeleted object`

    An agent proxy rule was deleted.

    - `type: optional "ccr_agent_proxy_rule_deleted"`

      default: ccr_agent_proxy_rule_deleted

    - `actor: APIActor or UserActor or UnauthenticatedUserActor or 9 more`

      - `APIActor object`

        - `type: optional "api_actor"`

          default: api_actor

        - `api_key_id: string`

        - `ip_address: string`

        - `user_agent: string`

      - `UserActor object`

        - `type: optional "user_actor"`

          default: user_actor

        - `email_address: string`

          format: email

        - `ip_address: string`

        - `user_agent: string`

        - `user_id: string`

      - `UnauthenticatedUserActor object`

        - `type: optional "unauthenticated_user_actor"`

          default: unauthenticated_user_actor

        - `ip_address: string`

        - `user_agent: string`

        - `unauthenticated_email_address: optional string or null`

          format: email

      - `AnthropicActor object`

        - `type: optional "anthropic_actor"`

          default: anthropic_actor

        - `email_address: optional string or null`

          format: email

      - `SystemActor object`

        Automated background processing performed by Anthropic systems, acting
        without a user or customer credential.

        - `type: optional "system_actor"`

          default: system_actor

        - `service: optional string or null`

          Name of the automated process that performed the action, when known.

      - `AgentActor object`

        An agent acting under its own identity rather than a user's.

        - `type: optional "agent_actor"`

          default: agent_actor

        - `agent_id: string`

          The agent's ID, such as "cagt_01HX...".

      - `AdminAPIKeyActor object`

        - `type: optional "admin_api_key_actor"`

          default: admin_api_key_actor

        - `admin_api_key_id: string`

        - `ip_address: string`

        - `user_agent: string`

      - `ServiceAccountActor object`

        - `type: optional "service_account_actor"`

          default: service_account_actor

        - `ip_address: string`

        - `service_account_id: string`

        - `user_agent: string`

      - `ScimDirectorySyncActor object`

        - `type: optional "scim_directory_sync_actor"`

          default: scim_directory_sync_actor

        - `directory_id: string`

        - `workos_event_id: string`

        - `idp_connection_type: optional string or null`

      - `FederatedIdentityActor object`

        A federated external workload authenticated via a verified OIDC token.

        Carries the verified issuer, subject, and audience claims from the
        presented JWT.

        - `type: optional "federated_identity_actor"`

          default: federated_identity_actor

        - `issuer: string`

        - `subject: string`

        - `audience: optional array of string`

        - `ip_address: optional string or null`

        - `user_agent: optional string or null`

      - `FederatedActor object`

        An external identity asserted by a trusted provider — a cloud-provider
        gateway or a customer-registered federation issuer — acting without an
        Anthropic-provisioned account or service account.

        - `type: optional "federated_actor"`

          default: federated_actor

        - `provider: Aws or Azure or Gcp or Oidc`

          - `Aws object`

            Asserting party: the AWS account the organization is bound to.

            - `type: optional "aws"`

              default: aws

            - `account_id: string`

            - `signed_principal: string`

              The AWS-signed ARN of the IAM principal that requested the token.

          - `Azure object`

            Asserting party: the Azure subscription the organization is bound to.

            - `type: optional "azure"`

              default: azure

            - `subscription_id: string`

          - `Gcp object`

            Asserting party: the GCP project the organization is bound to.

            - `type: optional "gcp"`

              default: gcp

            - `project_number: string`

          - `Oidc object`

            Asserting party: a customer-registered OIDC federation issuer.

            - `type: optional "oidc"`

              default: oidc

            - `issuer: optional string or null`

              The federation issuer's URL. Null when the presented credential failed verification.

        - `ip_address: optional string or null`

        - `subject: optional string or null`

          The provider's verified identifier for the caller; its form depends on the provider.

        - `user_agent: optional string or null`

      - `AttestedDeviceActor object`

        An attested mobile device authenticated via Apple App Attest.

        - `type: optional "attested_device_actor"`

          default: attested_device_actor

        - `external_client_id: string`

        - `kid_hash: string`

        - `ip_address: optional string or null`

        - `user_agent: optional string or null`

    - `deleted_with_profile: boolean`

      True when this deletion happened as part of deleting the whole profile (profile_id names the deleted profile). At most one of deleted_with_profile / cascade_trigger_credential_id is set; both unset means a direct DeleteAgentProxyRule call or a provisioning-link reject (RejectAgentProxyProvisionedCredential) — the reject case also emits CcrAgentProxyProvisioningCredentialRejected with the same rule_id in the same batch.

    - `profile_id: string`

      The agent proxy profile the rule belonged to, e.g. "capp_01HX...".

    - `rule_id: string`

      The rule that was deleted, e.g. "apr_01HX...".

    - `id: optional string`

      Unique identifier for the activity e.g. 'activity_abcd1234'

    - `cascade_trigger_credential_id: optional string or null`

      Set when this deletion was triggered by a cascading DeleteAgentProxyCredential (the rule inject_credential-referenced the deleted credential). Unset for a direct DeleteAgentProxyRule call, for the profile-delete cascade (see deleted_with_profile), and for a provisioning-link reject that removed the provisioned rule.

    - `created_at: optional string`

      When this activity occurred.

      format: date-time

    - `organization_id: optional string or null`

      Organization ID this activity is associated with

    - `organization_uuid: optional string or null`

      Organization UUID where the activity occurred. Null when the activity is not tied to an organization (for example, login and logout events or calls to the Compliance API).

  - `CcrAgentProxyRuleUpdated object`

    An agent proxy rule was updated. An update replaces everything the rule matches and does, so the host name patterns here are the rule's complete set after the update.

    - `type: optional "ccr_agent_proxy_rule_updated"`

      default: ccr_agent_proxy_rule_updated

    - `action: "allow" or "deny" or "require_approval" or "unspecified"`

      What the rule does with a matching request.

      - `"allow"`

      - `"deny"`

      - `"require_approval"`

      - `"unspecified"`

    - `actor: APIActor or UserActor or UnauthenticatedUserActor or 9 more`

      - `APIActor object`

        - `type: optional "api_actor"`

          default: api_actor

        - `api_key_id: string`

        - `ip_address: string`

        - `user_agent: string`

      - `UserActor object`

        - `type: optional "user_actor"`

          default: user_actor

        - `email_address: string`

          format: email

        - `ip_address: string`

        - `user_agent: string`

        - `user_id: string`

      - `UnauthenticatedUserActor object`

        - `type: optional "unauthenticated_user_actor"`

          default: unauthenticated_user_actor

        - `ip_address: string`

        - `user_agent: string`

        - `unauthenticated_email_address: optional string or null`

          format: email

      - `AnthropicActor object`

        - `type: optional "anthropic_actor"`

          default: anthropic_actor

        - `email_address: optional string or null`

          format: email

      - `SystemActor object`

        Automated background processing performed by Anthropic systems, acting
        without a user or customer credential.

        - `type: optional "system_actor"`

          default: system_actor

        - `service: optional string or null`

          Name of the automated process that performed the action, when known.

      - `AgentActor object`

        An agent acting under its own identity rather than a user's.

        - `type: optional "agent_actor"`

          default: agent_actor

        - `agent_id: string`

          The agent's ID, such as "cagt_01HX...".

      - `AdminAPIKeyActor object`

        - `type: optional "admin_api_key_actor"`

          default: admin_api_key_actor

        - `admin_api_key_id: string`

        - `ip_address: string`

        - `user_agent: string`

      - `ServiceAccountActor object`

        - `type: optional "service_account_actor"`

          default: service_account_actor

        - `ip_address: string`

        - `service_account_id: string`

        - `user_agent: string`

      - `ScimDirectorySyncActor object`

        - `type: optional "scim_directory_sync_actor"`

          default: scim_directory_sync_actor

        - `directory_id: string`

        - `workos_event_id: string`

        - `idp_connection_type: optional string or null`

      - `FederatedIdentityActor object`

        A federated external workload authenticated via a verified OIDC token.

        Carries the verified issuer, subject, and audience claims from the
        presented JWT.

        - `type: optional "federated_identity_actor"`

          default: federated_identity_actor

        - `issuer: string`

        - `subject: string`

        - `audience: optional array of string`

        - `ip_address: optional string or null`

        - `user_agent: optional string or null`

      - `FederatedActor object`

        An external identity asserted by a trusted provider — a cloud-provider
        gateway or a customer-registered federation issuer — acting without an
        Anthropic-provisioned account or service account.

        - `type: optional "federated_actor"`

          default: federated_actor

        - `provider: Aws or Azure or Gcp or Oidc`

          - `Aws object`

            Asserting party: the AWS account the organization is bound to.

            - `type: optional "aws"`

              default: aws

            - `account_id: string`

            - `signed_principal: string`

              The AWS-signed ARN of the IAM principal that requested the token.

          - `Azure object`

            Asserting party: the Azure subscription the organization is bound to.

            - `type: optional "azure"`

              default: azure

            - `subscription_id: string`

          - `Gcp object`

            Asserting party: the GCP project the organization is bound to.

            - `type: optional "gcp"`

              default: gcp

            - `project_number: string`

          - `Oidc object`

            Asserting party: a customer-registered OIDC federation issuer.

            - `type: optional "oidc"`

              default: oidc

            - `issuer: optional string or null`

              The federation issuer's URL. Null when the presented credential failed verification.

        - `ip_address: optional string or null`

        - `subject: optional string or null`

          The provider's verified identifier for the caller; its form depends on the provider.

        - `user_agent: optional string or null`

      - `AttestedDeviceActor object`

        An attested mobile device authenticated via Apple App Attest.

        - `type: optional "attested_device_actor"`

          default: attested_device_actor

        - `external_client_id: string`

        - `kid_hash: string`

        - `ip_address: optional string or null`

        - `user_agent: optional string or null`

    - `has_condition: boolean`

      Whether the rule carries a custom condition expression that further narrows the requests it matches beyond the host name patterns, ports, methods and paths.

    - `hosts_truncated: boolean`

      Whether hosts was capped and omits some of the configured host name patterns.

    - `injects_credential: boolean`

      Whether the rule adds a managed credential to the requests it allows.

    - `mode: "disabled" or "enforce" or "shadow" or "unspecified"`

      Whether the rule is enforced, only observed, or switched off.

      - `"disabled"`

      - `"enforce"`

      - `"shadow"`

      - `"unspecified"`

    - `path_pattern_count: number`

      How many request path patterns (prefixes or regular expressions) narrow the requests the rule matches after the update; 0 when the rule matches every path.

    - `ports_truncated: boolean`

      Whether ports was capped and omits some of the configured ports.

    - `priority: number`

      Where the rule is evaluated among the profile's rules: a lower number is evaluated first, and the first matching rule decides the request.

    - `profile_id: string`

      The agent proxy profile the rule belongs to, e.g. "capp_01HX...".

    - `protocol: "http" or "mysql" or "postgres" or 3 more`

      The kind of connection the rule applies to.

      - `"http"`

      - `"mysql"`

      - `"postgres"`

      - `"ssh"`

      - `"tcp"`

      - `"unspecified"`

    - `rule_id: string`

      The rule that was updated, e.g. "apr_01HX...".

    - `version: number`

      The rule's version after the update; it increases by one on every update.

    - `id: optional string`

      Unique identifier for the activity e.g. 'activity_abcd1234'

    - `created_at: optional string`

      When this activity occurred.

      format: date-time

    - `hosts: optional array of string`

      The host name patterns the rule matches after the update, in canonical form (lowercase, internationalized names in their ASCII encoding). At most 100 entries are included; hosts_truncated indicates when the configured set is larger.

    - `injected_credential_id: optional string or null`

      The managed credential the rule adds to the requests it allows, e.g. "apc_01HX...". Unset when the rule adds none.

    - `methods: optional array of string`

      The HTTP methods the rule matches after the update, e.g. `GET`. Empty when the rule matches every method.

    - `mutation_kinds: optional array of "inject_credential" or "route_to" or "set_header" or 2 more`

      The kinds of change the rule makes to the requests it allows after the update, each listed once.

      - `"inject_credential"`

      - `"route_to"`

      - `"set_header"`

      - `"strip_header"`

      - `"unspecified"`

    - `organization_id: optional string or null`

      Organization ID this activity is associated with

    - `organization_uuid: optional string or null`

      Organization UUID where the activity occurred. Null when the activity is not tied to an organization (for example, login and logout events or calls to the Compliance API).

    - `ports: optional array of number`

      The TCP ports the rule matches, e.g. 443. At most 100 entries are included; ports_truncated indicates when the configured set is larger.

    - `route_to_destination_id: optional string or null`

      The configured destination the rule sends allowed requests to instead of the host they name, e.g. "apd_01HX...". Unset when the rule reroutes nothing.

  - `CcrAgentSlackAccessScopeCreated object`

    A Claude Code agent was granted access to read or write in an additional Slack channel beyond the one it is assigned to.

    - `type: optional "ccr_agent_slack_access_scope_created"`

      default: ccr_agent_slack_access_scope_created

    - `actor: APIActor or UserActor or UnauthenticatedUserActor or 9 more`

      - `APIActor object`

        - `type: optional "api_actor"`

          default: api_actor

        - `api_key_id: string`

        - `ip_address: string`

        - `user_agent: string`

      - `UserActor object`

        - `type: optional "user_actor"`

          default: user_actor

        - `email_address: string`

          format: email

        - `ip_address: string`

        - `user_agent: string`

        - `user_id: string`

      - `UnauthenticatedUserActor object`

        - `type: optional "unauthenticated_user_actor"`

          default: unauthenticated_user_actor

        - `ip_address: string`

        - `user_agent: string`

        - `unauthenticated_email_address: optional string or null`

          format: email

      - `AnthropicActor object`

        - `type: optional "anthropic_actor"`

          default: anthropic_actor

        - `email_address: optional string or null`

          format: email

      - `SystemActor object`

        Automated background processing performed by Anthropic systems, acting
        without a user or customer credential.

        - `type: optional "system_actor"`

          default: system_actor

        - `service: optional string or null`

          Name of the automated process that performed the action, when known.

      - `AgentActor object`

        An agent acting under its own identity rather than a user's.

        - `type: optional "agent_actor"`

          default: agent_actor

        - `agent_id: string`

          The agent's ID, such as "cagt_01HX...".

      - `AdminAPIKeyActor object`

        - `type: optional "admin_api_key_actor"`

          default: admin_api_key_actor

        - `admin_api_key_id: string`

        - `ip_address: string`

        - `user_agent: string`

      - `ServiceAccountActor object`

        - `type: optional "service_account_actor"`

          default: service_account_actor

        - `ip_address: string`

        - `service_account_id: string`

        - `user_agent: string`

      - `ScimDirectorySyncActor object`

        - `type: optional "scim_directory_sync_actor"`

          default: scim_directory_sync_actor

        - `directory_id: string`

        - `workos_event_id: string`

        - `idp_connection_type: optional string or null`

      - `FederatedIdentityActor object`

        A federated external workload authenticated via a verified OIDC token.

        Carries the verified issuer, subject, and audience claims from the
        presented JWT.

        - `type: optional "federated_identity_actor"`

          default: federated_identity_actor

        - `issuer: string`

        - `subject: string`

        - `audience: optional array of string`

        - `ip_address: optional string or null`

        - `user_agent: optional string or null`

      - `FederatedActor object`

        An external identity asserted by a trusted provider — a cloud-provider
        gateway or a customer-registered federation issuer — acting without an
        Anthropic-provisioned account or service account.

        - `type: optional "federated_actor"`

          default: federated_actor

        - `provider: Aws or Azure or Gcp or Oidc`

          - `Aws object`

            Asserting party: the AWS account the organization is bound to.

            - `type: optional "aws"`

              default: aws

            - `account_id: string`

            - `signed_principal: string`

              The AWS-signed ARN of the IAM principal that requested the token.

          - `Azure object`

            Asserting party: the Azure subscription the organization is bound to.

            - `type: optional "azure"`

              default: azure

            - `subscription_id: string`

          - `Gcp object`

            Asserting party: the GCP project the organization is bound to.

            - `type: optional "gcp"`

              default: gcp

            - `project_number: string`

          - `Oidc object`

            Asserting party: a customer-registered OIDC federation issuer.

            - `type: optional "oidc"`

              default: oidc

            - `issuer: optional string or null`

              The federation issuer's URL. Null when the presented credential failed verification.

        - `ip_address: optional string or null`

        - `subject: optional string or null`

          The provider's verified identifier for the caller; its form depends on the provider.

        - `user_agent: optional string or null`

      - `AttestedDeviceActor object`

        An attested mobile device authenticated via Apple App Attest.

        - `type: optional "attested_device_actor"`

          default: attested_device_actor

        - `external_client_id: string`

        - `kid_hash: string`

        - `ip_address: optional string or null`

        - `user_agent: optional string or null`

    - `agent_id: string`

      The agent that was granted access, e.g. "cagt_01HX...".

    - `can_write: boolean`

      Whether the grant includes permission to post messages in the channel, in addition to reading it.

    - `slack_channel_id: string`

      The Slack channel the agent was granted access to, e.g. "C01ABC...". Empty when the grant covers the entire workspace.

    - `slack_team_id: string`

      The Slack workspace containing the channel, e.g. "T01ABC...".

    - `id: optional string`

      Unique identifier for the activity e.g. 'activity_abcd1234'

    - `created_at: optional string`

      When this activity occurred.

      format: date-time

    - `organization_id: optional string or null`

      Organization ID this activity is associated with

    - `organization_uuid: optional string or null`

      Organization UUID where the activity occurred. Null when the activity is not tied to an organization (for example, login and logout events or calls to the Compliance API).

  - `CcrAgentSlackAccessScopeDeleted object`

    A Claude Code agent's access to an additional Slack channel was revoked.

    - `type: optional "ccr_agent_slack_access_scope_deleted"`

      default: ccr_agent_slack_access_scope_deleted

    - `actor: APIActor or UserActor or UnauthenticatedUserActor or 9 more`

      - `APIActor object`

        - `type: optional "api_actor"`

          default: api_actor

        - `api_key_id: string`

        - `ip_address: string`

        - `user_agent: string`

      - `UserActor object`

        - `type: optional "user_actor"`

          default: user_actor

        - `email_address: string`

          format: email

        - `ip_address: string`

        - `user_agent: string`

        - `user_id: string`

      - `UnauthenticatedUserActor object`

        - `type: optional "unauthenticated_user_actor"`

          default: unauthenticated_user_actor

        - `ip_address: string`

        - `user_agent: string`

        - `unauthenticated_email_address: optional string or null`

          format: email

      - `AnthropicActor object`

        - `type: optional "anthropic_actor"`

          default: anthropic_actor

        - `email_address: optional string or null`

          format: email

      - `SystemActor object`

        Automated background processing performed by Anthropic systems, acting
        without a user or customer credential.

        - `type: optional "system_actor"`

          default: system_actor

        - `service: optional string or null`

          Name of the automated process that performed the action, when known.

      - `AgentActor object`

        An agent acting under its own identity rather than a user's.

        - `type: optional "agent_actor"`

          default: agent_actor

        - `agent_id: string`

          The agent's ID, such as "cagt_01HX...".

      - `AdminAPIKeyActor object`

        - `type: optional "admin_api_key_actor"`

          default: admin_api_key_actor

        - `admin_api_key_id: string`

        - `ip_address: string`

        - `user_agent: string`

      - `ServiceAccountActor object`

        - `type: optional "service_account_actor"`

          default: service_account_actor

        - `ip_address: string`

        - `service_account_id: string`

        - `user_agent: string`

      - `ScimDirectorySyncActor object`

        - `type: optional "scim_directory_sync_actor"`

          default: scim_directory_sync_actor

        - `directory_id: string`

        - `workos_event_id: string`

        - `idp_connection_type: optional string or null`

      - `FederatedIdentityActor object`

        A federated external workload authenticated via a verified OIDC token.

        Carries the verified issuer, subject, and audience claims from the
        presented JWT.

        - `type: optional "federated_identity_actor"`

          default: federated_identity_actor

        - `issuer: string`

        - `subject: string`

        - `audience: optional array of string`

        - `ip_address: optional string or null`

        - `user_agent: optional string or null`

      - `FederatedActor object`

        An external identity asserted by a trusted provider — a cloud-provider
        gateway or a customer-registered federation issuer — acting without an
        Anthropic-provisioned account or service account.

        - `type: optional "federated_actor"`

          default: federated_actor

        - `provider: Aws or Azure or Gcp or Oidc`

          - `Aws object`

            Asserting party: the AWS account the organization is bound to.

            - `type: optional "aws"`

              default: aws

            - `account_id: string`

            - `signed_principal: string`

              The AWS-signed ARN of the IAM principal that requested the token.

          - `Azure object`

            Asserting party: the Azure subscription the organization is bound to.

            - `type: optional "azure"`

              default: azure

            - `subscription_id: string`

          - `Gcp object`

            Asserting party: the GCP project the organization is bound to.

            - `type: optional "gcp"`

              default: gcp

            - `project_number: string`

          - `Oidc object`

            Asserting party: a customer-registered OIDC federation issuer.

            - `type: optional "oidc"`

              default: oidc

            - `issuer: optional string or null`

              The federation issuer's URL. Null when the presented credential failed verification.

        - `ip_address: optional string or null`

        - `subject: optional string or null`

          The provider's verified identifier for the caller; its form depends on the provider.

        - `user_agent: optional string or null`

      - `AttestedDeviceActor object`

        An attested mobile device authenticated via Apple App Attest.

        - `type: optional "attested_device_actor"`

          default: attested_device_actor

        - `external_client_id: string`

        - `kid_hash: string`

        - `ip_address: optional string or null`

        - `user_agent: optional string or null`

    - `agent_id: string`

      The agent whose access was revoked, e.g. "cagt_01HX...".

    - `slack_channel_id: string`

      The Slack channel the agent's access was revoked from, e.g. "C01ABC...". Empty when the revoked grant covered the entire workspace.

    - `slack_team_id: string`

      The Slack workspace containing the channel, e.g. "T01ABC...".

    - `id: optional string`

      Unique identifier for the activity e.g. 'activity_abcd1234'

    - `created_at: optional string`

      When this activity occurred.

      format: date-time

    - `organization_id: optional string or null`

      Organization ID this activity is associated with

    - `organization_uuid: optional string or null`

      Organization UUID where the activity occurred. Null when the activity is not tied to an organization (for example, login and logout events or calls to the Compliance API).

  - `CcrAgentSlackBindingCreated object`

    A Claude Code agent was assigned to a Slack channel or workspace as its dedicated agent.

    - `type: optional "ccr_agent_slack_binding_created"`

      default: ccr_agent_slack_binding_created

    - `actor: APIActor or UserActor or UnauthenticatedUserActor or 9 more`

      - `APIActor object`

        - `type: optional "api_actor"`

          default: api_actor

        - `api_key_id: string`

        - `ip_address: string`

        - `user_agent: string`

      - `UserActor object`

        - `type: optional "user_actor"`

          default: user_actor

        - `email_address: string`

          format: email

        - `ip_address: string`

        - `user_agent: string`

        - `user_id: string`

      - `UnauthenticatedUserActor object`

        - `type: optional "unauthenticated_user_actor"`

          default: unauthenticated_user_actor

        - `ip_address: string`

        - `user_agent: string`

        - `unauthenticated_email_address: optional string or null`

          format: email

      - `AnthropicActor object`

        - `type: optional "anthropic_actor"`

          default: anthropic_actor

        - `email_address: optional string or null`

          format: email

      - `SystemActor object`

        Automated background processing performed by Anthropic systems, acting
        without a user or customer credential.

        - `type: optional "system_actor"`

          default: system_actor

        - `service: optional string or null`

          Name of the automated process that performed the action, when known.

      - `AgentActor object`

        An agent acting under its own identity rather than a user's.

        - `type: optional "agent_actor"`

          default: agent_actor

        - `agent_id: string`

          The agent's ID, such as "cagt_01HX...".

      - `AdminAPIKeyActor object`

        - `type: optional "admin_api_key_actor"`

          default: admin_api_key_actor

        - `admin_api_key_id: string`

        - `ip_address: string`

        - `user_agent: string`

      - `ServiceAccountActor object`

        - `type: optional "service_account_actor"`

          default: service_account_actor

        - `ip_address: string`

        - `service_account_id: string`

        - `user_agent: string`

      - `ScimDirectorySyncActor object`

        - `type: optional "scim_directory_sync_actor"`

          default: scim_directory_sync_actor

        - `directory_id: string`

        - `workos_event_id: string`

        - `idp_connection_type: optional string or null`

      - `FederatedIdentityActor object`

        A federated external workload authenticated via a verified OIDC token.

        Carries the verified issuer, subject, and audience claims from the
        presented JWT.

        - `type: optional "federated_identity_actor"`

          default: federated_identity_actor

        - `issuer: string`

        - `subject: string`

        - `audience: optional array of string`

        - `ip_address: optional string or null`

        - `user_agent: optional string or null`

      - `FederatedActor object`

        An external identity asserted by a trusted provider — a cloud-provider
        gateway or a customer-registered federation issuer — acting without an
        Anthropic-provisioned account or service account.

        - `type: optional "federated_actor"`

          default: federated_actor

        - `provider: Aws or Azure or Gcp or Oidc`

          - `Aws object`

            Asserting party: the AWS account the organization is bound to.

            - `type: optional "aws"`

              default: aws

            - `account_id: string`

            - `signed_principal: string`

              The AWS-signed ARN of the IAM principal that requested the token.

          - `Azure object`

            Asserting party: the Azure subscription the organization is bound to.

            - `type: optional "azure"`

              default: azure

            - `subscription_id: string`

          - `Gcp object`

            Asserting party: the GCP project the organization is bound to.

            - `type: optional "gcp"`

              default: gcp

            - `project_number: string`

          - `Oidc object`

            Asserting party: a customer-registered OIDC federation issuer.

            - `type: optional "oidc"`

              default: oidc

            - `issuer: optional string or null`

              The federation issuer's URL. Null when the presented credential failed verification.

        - `ip_address: optional string or null`

        - `subject: optional string or null`

          The provider's verified identifier for the caller; its form depends on the provider.

        - `user_agent: optional string or null`

      - `AttestedDeviceActor object`

        An attested mobile device authenticated via Apple App Attest.

        - `type: optional "attested_device_actor"`

          default: attested_device_actor

        - `external_client_id: string`

        - `kid_hash: string`

        - `ip_address: optional string or null`

        - `user_agent: optional string or null`

    - `agent_id: string`

      The agent the binding was created for, e.g. "cagt_01HX...".

    - `slack_channel_id: string`

      The Slack channel the agent was assigned to, e.g. "C01ABC...". Empty when the agent was assigned to the entire workspace.

    - `slack_team_id: string`

      The Slack workspace the agent was assigned to, e.g. "T01ABC...".

    - `id: optional string`

      Unique identifier for the activity e.g. 'activity_abcd1234'

    - `created_at: optional string`

      When this activity occurred.

      format: date-time

    - `organization_id: optional string or null`

      Organization ID this activity is associated with

    - `organization_uuid: optional string or null`

      Organization UUID where the activity occurred. Null when the activity is not tied to an organization (for example, login and logout events or calls to the Compliance API).

  - `CcrAgentSlackBindingDeleted object`

    A Claude Code agent's assignment to a Slack channel or workspace was removed.

    - `type: optional "ccr_agent_slack_binding_deleted"`

      default: ccr_agent_slack_binding_deleted

    - `actor: APIActor or UserActor or UnauthenticatedUserActor or 9 more`

      - `APIActor object`

        - `type: optional "api_actor"`

          default: api_actor

        - `api_key_id: string`

        - `ip_address: string`

        - `user_agent: string`

      - `UserActor object`

        - `type: optional "user_actor"`

          default: user_actor

        - `email_address: string`

          format: email

        - `ip_address: string`

        - `user_agent: string`

        - `user_id: string`

      - `UnauthenticatedUserActor object`

        - `type: optional "unauthenticated_user_actor"`

          default: unauthenticated_user_actor

        - `ip_address: string`

        - `user_agent: string`

        - `unauthenticated_email_address: optional string or null`

          format: email

      - `AnthropicActor object`

        - `type: optional "anthropic_actor"`

          default: anthropic_actor

        - `email_address: optional string or null`

          format: email

      - `SystemActor object`

        Automated background processing performed by Anthropic systems, acting
        without a user or customer credential.

        - `type: optional "system_actor"`

          default: system_actor

        - `service: optional string or null`

          Name of the automated process that performed the action, when known.

      - `AgentActor object`

        An agent acting under its own identity rather than a user's.

        - `type: optional "agent_actor"`

          default: agent_actor

        - `agent_id: string`

          The agent's ID, such as "cagt_01HX...".

      - `AdminAPIKeyActor object`

        - `type: optional "admin_api_key_actor"`

          default: admin_api_key_actor

        - `admin_api_key_id: string`

        - `ip_address: string`

        - `user_agent: string`

      - `ServiceAccountActor object`

        - `type: optional "service_account_actor"`

          default: service_account_actor

        - `ip_address: string`

        - `service_account_id: string`

        - `user_agent: string`

      - `ScimDirectorySyncActor object`

        - `type: optional "scim_directory_sync_actor"`

          default: scim_directory_sync_actor

        - `directory_id: string`

        - `workos_event_id: string`

        - `idp_connection_type: optional string or null`

      - `FederatedIdentityActor object`

        A federated external workload authenticated via a verified OIDC token.

        Carries the verified issuer, subject, and audience claims from the
        presented JWT.

        - `type: optional "federated_identity_actor"`

          default: federated_identity_actor

        - `issuer: string`

        - `subject: string`

        - `audience: optional array of string`

        - `ip_address: optional string or null`

        - `user_agent: optional string or null`

      - `FederatedActor object`

        An external identity asserted by a trusted provider — a cloud-provider
        gateway or a customer-registered federation issuer — acting without an
        Anthropic-provisioned account or service account.

        - `type: optional "federated_actor"`

          default: federated_actor

        - `provider: Aws or Azure or Gcp or Oidc`

          - `Aws object`

            Asserting party: the AWS account the organization is bound to.

            - `type: optional "aws"`

              default: aws

            - `account_id: string`

            - `signed_principal: string`

              The AWS-signed ARN of the IAM principal that requested the token.

          - `Azure object`

            Asserting party: the Azure subscription the organization is bound to.

            - `type: optional "azure"`

              default: azure

            - `subscription_id: string`

          - `Gcp object`

            Asserting party: the GCP project the organization is bound to.

            - `type: optional "gcp"`

              default: gcp

            - `project_number: string`

          - `Oidc object`

            Asserting party: a customer-registered OIDC federation issuer.

            - `type: optional "oidc"`

              default: oidc

            - `issuer: optional string or null`

              The federation issuer's URL. Null when the presented credential failed verification.

        - `ip_address: optional string or null`

        - `subject: optional string or null`

          The provider's verified identifier for the caller; its form depends on the provider.

        - `user_agent: optional string or null`

      - `AttestedDeviceActor object`

        An attested mobile device authenticated via Apple App Attest.

        - `type: optional "attested_device_actor"`

          default: attested_device_actor

        - `external_client_id: string`

        - `kid_hash: string`

        - `ip_address: optional string or null`

        - `user_agent: optional string or null`

    - `agent_id: string`

      The agent the binding was removed from, e.g. "cagt_01HX...".

    - `slack_channel_id: string`

      The Slack channel the agent was unassigned from, e.g. "C01ABC...". Empty when the assignment covered the entire workspace.

    - `slack_team_id: string`

      The Slack workspace the agent was unassigned from, e.g. "T01ABC...".

    - `id: optional string`

      Unique identifier for the activity e.g. 'activity_abcd1234'

    - `created_at: optional string`

      When this activity occurred.

      format: date-time

    - `organization_id: optional string or null`

      Organization ID this activity is associated with

    - `organization_uuid: optional string or null`

      Organization UUID where the activity occurred. Null when the activity is not tied to an organization (for example, login and logout events or calls to the Compliance API).

  - `CcrAgentUpdated object`

    A Claude Code agent's configuration was updated. Also emitted with updated_fields ["is_virtual"] alone when an auto-provisioned agent is promoted to a configured one, whether by an update request targeting it or by binding an agent proxy profile to it.

    - `type: optional "ccr_agent_updated"`

      default: ccr_agent_updated

    - `actor: APIActor or UserActor or UnauthenticatedUserActor or 9 more`

      - `APIActor object`

        - `type: optional "api_actor"`

          default: api_actor

        - `api_key_id: string`

        - `ip_address: string`

        - `user_agent: string`

      - `UserActor object`

        - `type: optional "user_actor"`

          default: user_actor

        - `email_address: string`

          format: email

        - `ip_address: string`

        - `user_agent: string`

        - `user_id: string`

      - `UnauthenticatedUserActor object`

        - `type: optional "unauthenticated_user_actor"`

          default: unauthenticated_user_actor

        - `ip_address: string`

        - `user_agent: string`

        - `unauthenticated_email_address: optional string or null`

          format: email

      - `AnthropicActor object`

        - `type: optional "anthropic_actor"`

          default: anthropic_actor

        - `email_address: optional string or null`

          format: email

      - `SystemActor object`

        Automated background processing performed by Anthropic systems, acting
        without a user or customer credential.

        - `type: optional "system_actor"`

          default: system_actor

        - `service: optional string or null`

          Name of the automated process that performed the action, when known.

      - `AgentActor object`

        An agent acting under its own identity rather than a user's.

        - `type: optional "agent_actor"`

          default: agent_actor

        - `agent_id: string`

          The agent's ID, such as "cagt_01HX...".

      - `AdminAPIKeyActor object`

        - `type: optional "admin_api_key_actor"`

          default: admin_api_key_actor

        - `admin_api_key_id: string`

        - `ip_address: string`

        - `user_agent: string`

      - `ServiceAccountActor object`

        - `type: optional "service_account_actor"`

          default: service_account_actor

        - `ip_address: string`

        - `service_account_id: string`

        - `user_agent: string`

      - `ScimDirectorySyncActor object`

        - `type: optional "scim_directory_sync_actor"`

          default: scim_directory_sync_actor

        - `directory_id: string`

        - `workos_event_id: string`

        - `idp_connection_type: optional string or null`

      - `FederatedIdentityActor object`

        A federated external workload authenticated via a verified OIDC token.

        Carries the verified issuer, subject, and audience claims from the
        presented JWT.

        - `type: optional "federated_identity_actor"`

          default: federated_identity_actor

        - `issuer: string`

        - `subject: string`

        - `audience: optional array of string`

        - `ip_address: optional string or null`

        - `user_agent: optional string or null`

      - `FederatedActor object`

        An external identity asserted by a trusted provider — a cloud-provider
        gateway or a customer-registered federation issuer — acting without an
        Anthropic-provisioned account or service account.

        - `type: optional "federated_actor"`

          default: federated_actor

        - `provider: Aws or Azure or Gcp or Oidc`

          - `Aws object`

            Asserting party: the AWS account the organization is bound to.

            - `type: optional "aws"`

              default: aws

            - `account_id: string`

            - `signed_principal: string`

              The AWS-signed ARN of the IAM principal that requested the token.

          - `Azure object`

            Asserting party: the Azure subscription the organization is bound to.

            - `type: optional "azure"`

              default: azure

            - `subscription_id: string`

          - `Gcp object`

            Asserting party: the GCP project the organization is bound to.

            - `type: optional "gcp"`

              default: gcp

            - `project_number: string`

          - `Oidc object`

            Asserting party: a customer-registered OIDC federation issuer.

            - `type: optional "oidc"`

              default: oidc

            - `issuer: optional string or null`

              The federation issuer's URL. Null when the presented credential failed verification.

        - `ip_address: optional string or null`

        - `subject: optional string or null`

          The provider's verified identifier for the caller; its form depends on the provider.

        - `user_agent: optional string or null`

      - `AttestedDeviceActor object`

        An attested mobile device authenticated via Apple App Attest.

        - `type: optional "attested_device_actor"`

          default: attested_device_actor

        - `external_client_id: string`

        - `kid_hash: string`

        - `ip_address: optional string or null`

        - `user_agent: optional string or null`

    - `agent_id: string`

      The agent that was updated, e.g. "cagt_01HX...".

    - `default_source_urls_truncated: boolean`

      Whether default_source_urls was capped and omits some of the granted repositories.

    - `omitted_source_url_count: number`

      Number of default repository entries that could not be safely rendered as a credential-free URL and were omitted from default_source_urls. A non-zero value with an empty list means repositories were granted but could not be displayed — not that all repositories were removed.

    - `id: optional string`

      Unique identifier for the activity e.g. 'activity_abcd1234'

    - `created_at: optional string`

      When this activity occurred.

      format: date-time

    - `default_source_urls: optional array of string`

      The agent's default repository URLs after the update, reduced to scheme, host, and path — credentials and query parameters are never included. Populated only when the update changed them — "default_source_urls" appears in updated_fields. Empty while listed in updated_fields AND omitted_source_url_count is 0 means all default repositories were removed. At most 100 entries are included; default_source_urls_truncated indicates when more were granted.

    - `delegation_result_policy: optional string or null`

      The agent's review policy for Claude Tag tasks that use a member's personal connectors, after the update: "choice" (each member chooses), "review" (members review every result), "direct" (reviewing every result is not offered), or "default" when the update removed the agent's own value. Owners set it for the whole organization, on the organization-level agent. Takes effect only on the Enterprise plan. Present only when the update included it.

    - `guest_policy: optional string or null`

      The agent's response policy for Slack channels that include guest users and Slack Connect channels shared with other organizations, after the update: "allow", "restrict", "channel" (the agent responds, using only that channel's own content and configuration), or "default" when the update removed the agent-specific policy so the agent inherits the surrounding default. In Slack Connect channels "allow" gives at most "channel" access. Present only when the update changed it.

    - `organization_id: optional string or null`

      Organization ID this activity is associated with

    - `organization_uuid: optional string or null`

      Organization UUID where the activity occurred. Null when the activity is not tied to an organization (for example, login and logout events or calls to the Compliance API).

    - `slack_alias: optional string or null`

      The agent's Slack trigger word after the update. Present only when the update changed it. An empty value means the agent responds to bare "@Claude" mentions.

    - `updated_fields: optional array of string`

      Names of the configuration fields included in the update, e.g. "display_name", "system_prompt_addendum", "guest_policy". Includes "is_virtual" when this update was the first administrator action on an auto-provisioned agent — a durable state change even when no other field was supplied.

  - `CcrChannelManagerAdded object`

    An org owner/admin assigned an organization member to manage the Claude-in-Slack configuration of one Slack channel.

    - `type: optional "ccr_channel_manager_added"`

      default: ccr_channel_manager_added

    - `actor: APIActor or UserActor or UnauthenticatedUserActor or 9 more`

      - `APIActor object`

        - `type: optional "api_actor"`

          default: api_actor

        - `api_key_id: string`

        - `ip_address: string`

        - `user_agent: string`

      - `UserActor object`

        - `type: optional "user_actor"`

          default: user_actor

        - `email_address: string`

          format: email

        - `ip_address: string`

        - `user_agent: string`

        - `user_id: string`

      - `UnauthenticatedUserActor object`

        - `type: optional "unauthenticated_user_actor"`

          default: unauthenticated_user_actor

        - `ip_address: string`

        - `user_agent: string`

        - `unauthenticated_email_address: optional string or null`

          format: email

      - `AnthropicActor object`

        - `type: optional "anthropic_actor"`

          default: anthropic_actor

        - `email_address: optional string or null`

          format: email

      - `SystemActor object`

        Automated background processing performed by Anthropic systems, acting
        without a user or customer credential.

        - `type: optional "system_actor"`

          default: system_actor

        - `service: optional string or null`

          Name of the automated process that performed the action, when known.

      - `AgentActor object`

        An agent acting under its own identity rather than a user's.

        - `type: optional "agent_actor"`

          default: agent_actor

        - `agent_id: string`

          The agent's ID, such as "cagt_01HX...".

      - `AdminAPIKeyActor object`

        - `type: optional "admin_api_key_actor"`

          default: admin_api_key_actor

        - `admin_api_key_id: string`

        - `ip_address: string`

        - `user_agent: string`

      - `ServiceAccountActor object`

        - `type: optional "service_account_actor"`

          default: service_account_actor

        - `ip_address: string`

        - `service_account_id: string`

        - `user_agent: string`

      - `ScimDirectorySyncActor object`

        - `type: optional "scim_directory_sync_actor"`

          default: scim_directory_sync_actor

        - `directory_id: string`

        - `workos_event_id: string`

        - `idp_connection_type: optional string or null`

      - `FederatedIdentityActor object`

        A federated external workload authenticated via a verified OIDC token.

        Carries the verified issuer, subject, and audience claims from the
        presented JWT.

        - `type: optional "federated_identity_actor"`

          default: federated_identity_actor

        - `issuer: string`

        - `subject: string`

        - `audience: optional array of string`

        - `ip_address: optional string or null`

        - `user_agent: optional string or null`

      - `FederatedActor object`

        An external identity asserted by a trusted provider — a cloud-provider
        gateway or a customer-registered federation issuer — acting without an
        Anthropic-provisioned account or service account.

        - `type: optional "federated_actor"`

          default: federated_actor

        - `provider: Aws or Azure or Gcp or Oidc`

          - `Aws object`

            Asserting party: the AWS account the organization is bound to.

            - `type: optional "aws"`

              default: aws

            - `account_id: string`

            - `signed_principal: string`

              The AWS-signed ARN of the IAM principal that requested the token.

          - `Azure object`

            Asserting party: the Azure subscription the organization is bound to.

            - `type: optional "azure"`

              default: azure

            - `subscription_id: string`

          - `Gcp object`

            Asserting party: the GCP project the organization is bound to.

            - `type: optional "gcp"`

              default: gcp

            - `project_number: string`

          - `Oidc object`

            Asserting party: a customer-registered OIDC federation issuer.

            - `type: optional "oidc"`

              default: oidc

            - `issuer: optional string or null`

              The federation issuer's URL. Null when the presented credential failed verification.

        - `ip_address: optional string or null`

        - `subject: optional string or null`

          The provider's verified identifier for the caller; its form depends on the provider.

        - `user_agent: optional string or null`

      - `AttestedDeviceActor object`

        An attested mobile device authenticated via Apple App Attest.

        - `type: optional "attested_device_actor"`

          default: attested_device_actor

        - `external_client_id: string`

        - `kid_hash: string`

        - `ip_address: optional string or null`

        - `user_agent: optional string or null`

    - `agent_id: string`

      The channel's Claude agent (cagt_...) the assignment is recorded against.

    - `slack_channel_id: string`

      The Slack channel the member may now manage, e.g. "C01ABC...".

    - `slack_team_id: string`

      The Slack workspace containing the channel, e.g. "T01ABC...".

    - `user_id: string`

      Tagged ID of the member who was assigned.

    - `id: optional string`

      Unique identifier for the activity e.g. 'activity_abcd1234'

    - `created_at: optional string`

      When this activity occurred.

      format: date-time

    - `organization_id: optional string or null`

      Organization ID this activity is associated with

    - `organization_uuid: optional string or null`

      Organization UUID where the activity occurred. Null when the activity is not tied to an organization (for example, login and logout events or calls to the Compliance API).

  - `CcrChannelManagerRemoved object`

    An org owner/admin removed an organization member's assignment to manage the Claude-in-Slack configuration of one Slack channel.

    - `type: optional "ccr_channel_manager_removed"`

      default: ccr_channel_manager_removed

    - `actor: APIActor or UserActor or UnauthenticatedUserActor or 9 more`

      - `APIActor object`

        - `type: optional "api_actor"`

          default: api_actor

        - `api_key_id: string`

        - `ip_address: string`

        - `user_agent: string`

      - `UserActor object`

        - `type: optional "user_actor"`

          default: user_actor

        - `email_address: string`

          format: email

        - `ip_address: string`

        - `user_agent: string`

        - `user_id: string`

      - `UnauthenticatedUserActor object`

        - `type: optional "unauthenticated_user_actor"`

          default: unauthenticated_user_actor

        - `ip_address: string`

        - `user_agent: string`

        - `unauthenticated_email_address: optional string or null`

          format: email

      - `AnthropicActor object`

        - `type: optional "anthropic_actor"`

          default: anthropic_actor

        - `email_address: optional string or null`

          format: email

      - `SystemActor object`

        Automated background processing performed by Anthropic systems, acting
        without a user or customer credential.

        - `type: optional "system_actor"`

          default: system_actor

        - `service: optional string or null`

          Name of the automated process that performed the action, when known.

      - `AgentActor object`

        An agent acting under its own identity rather than a user's.

        - `type: optional "agent_actor"`

          default: agent_actor

        - `agent_id: string`

          The agent's ID, such as "cagt_01HX...".

      - `AdminAPIKeyActor object`

        - `type: optional "admin_api_key_actor"`

          default: admin_api_key_actor

        - `admin_api_key_id: string`

        - `ip_address: string`

        - `user_agent: string`

      - `ServiceAccountActor object`

        - `type: optional "service_account_actor"`

          default: service_account_actor

        - `ip_address: string`

        - `service_account_id: string`

        - `user_agent: string`

      - `ScimDirectorySyncActor object`

        - `type: optional "scim_directory_sync_actor"`

          default: scim_directory_sync_actor

        - `directory_id: string`

        - `workos_event_id: string`

        - `idp_connection_type: optional string or null`

      - `FederatedIdentityActor object`

        A federated external workload authenticated via a verified OIDC token.

        Carries the verified issuer, subject, and audience claims from the
        presented JWT.

        - `type: optional "federated_identity_actor"`

          default: federated_identity_actor

        - `issuer: string`

        - `subject: string`

        - `audience: optional array of string`

        - `ip_address: optional string or null`

        - `user_agent: optional string or null`

      - `FederatedActor object`

        An external identity asserted by a trusted provider — a cloud-provider
        gateway or a customer-registered federation issuer — acting without an
        Anthropic-provisioned account or service account.

        - `type: optional "federated_actor"`

          default: federated_actor

        - `provider: Aws or Azure or Gcp or Oidc`

          - `Aws object`

            Asserting party: the AWS account the organization is bound to.

            - `type: optional "aws"`

              default: aws

            - `account_id: string`

            - `signed_principal: string`

              The AWS-signed ARN of the IAM principal that requested the token.

          - `Azure object`

            Asserting party: the Azure subscription the organization is bound to.

            - `type: optional "azure"`

              default: azure

            - `subscription_id: string`

          - `Gcp object`

            Asserting party: the GCP project the organization is bound to.

            - `type: optional "gcp"`

              default: gcp

            - `project_number: string`

          - `Oidc object`

            Asserting party: a customer-registered OIDC federation issuer.

            - `type: optional "oidc"`

              default: oidc

            - `issuer: optional string or null`

              The federation issuer's URL. Null when the presented credential failed verification.

        - `ip_address: optional string or null`

        - `subject: optional string or null`

          The provider's verified identifier for the caller; its form depends on the provider.

        - `user_agent: optional string or null`

      - `AttestedDeviceActor object`

        An attested mobile device authenticated via Apple App Attest.

        - `type: optional "attested_device_actor"`

          default: attested_device_actor

        - `external_client_id: string`

        - `kid_hash: string`

        - `ip_address: optional string or null`

        - `user_agent: optional string or null`

    - `agent_id: string`

      The channel's Claude agent (cagt_...) the assignment was recorded against.

    - `slack_channel_id: string`

      The Slack channel the member managed, e.g. "C01ABC...".

    - `slack_team_id: string`

      The Slack workspace containing the channel, e.g. "T01ABC...".

    - `user_id: string`

      Tagged ID of the member whose assignment was removed.

    - `id: optional string`

      Unique identifier for the activity e.g. 'activity_abcd1234'

    - `created_at: optional string`

      When this activity occurred.

      format: date-time

    - `organization_id: optional string or null`

      Organization ID this activity is associated with

    - `organization_uuid: optional string or null`

      Organization UUID where the activity occurred. Null when the activity is not tied to an organization (for example, login and logout events or calls to the Compliance API).

  - `CcrCrossSessionMessageAccepted object`

    A message from one of a user's Claude Code cloud sessions was accepted into another of the same user's sessions that requires a trusted device. A cloud session has no device, so the server checked that the sending session requires a trusted device too. The message text is not recorded.

    - `type: optional "ccr_cross_session_message_accepted"`

      default: ccr_cross_session_message_accepted

    - `actor: APIActor or UserActor or UnauthenticatedUserActor or 9 more`

      - `APIActor object`

        - `type: optional "api_actor"`

          default: api_actor

        - `api_key_id: string`

        - `ip_address: string`

        - `user_agent: string`

      - `UserActor object`

        - `type: optional "user_actor"`

          default: user_actor

        - `email_address: string`

          format: email

        - `ip_address: string`

        - `user_agent: string`

        - `user_id: string`

      - `UnauthenticatedUserActor object`

        - `type: optional "unauthenticated_user_actor"`

          default: unauthenticated_user_actor

        - `ip_address: string`

        - `user_agent: string`

        - `unauthenticated_email_address: optional string or null`

          format: email

      - `AnthropicActor object`

        - `type: optional "anthropic_actor"`

          default: anthropic_actor

        - `email_address: optional string or null`

          format: email

      - `SystemActor object`

        Automated background processing performed by Anthropic systems, acting
        without a user or customer credential.

        - `type: optional "system_actor"`

          default: system_actor

        - `service: optional string or null`

          Name of the automated process that performed the action, when known.

      - `AgentActor object`

        An agent acting under its own identity rather than a user's.

        - `type: optional "agent_actor"`

          default: agent_actor

        - `agent_id: string`

          The agent's ID, such as "cagt_01HX...".

      - `AdminAPIKeyActor object`

        - `type: optional "admin_api_key_actor"`

          default: admin_api_key_actor

        - `admin_api_key_id: string`

        - `ip_address: string`

        - `user_agent: string`

      - `ServiceAccountActor object`

        - `type: optional "service_account_actor"`

          default: service_account_actor

        - `ip_address: string`

        - `service_account_id: string`

        - `user_agent: string`

      - `ScimDirectorySyncActor object`

        - `type: optional "scim_directory_sync_actor"`

          default: scim_directory_sync_actor

        - `directory_id: string`

        - `workos_event_id: string`

        - `idp_connection_type: optional string or null`

      - `FederatedIdentityActor object`

        A federated external workload authenticated via a verified OIDC token.

        Carries the verified issuer, subject, and audience claims from the
        presented JWT.

        - `type: optional "federated_identity_actor"`

          default: federated_identity_actor

        - `issuer: string`

        - `subject: string`

        - `audience: optional array of string`

        - `ip_address: optional string or null`

        - `user_agent: optional string or null`

      - `FederatedActor object`

        An external identity asserted by a trusted provider — a cloud-provider
        gateway or a customer-registered federation issuer — acting without an
        Anthropic-provisioned account or service account.

        - `type: optional "federated_actor"`

          default: federated_actor

        - `provider: Aws or Azure or Gcp or Oidc`

          - `Aws object`

            Asserting party: the AWS account the organization is bound to.

            - `type: optional "aws"`

              default: aws

            - `account_id: string`

            - `signed_principal: string`

              The AWS-signed ARN of the IAM principal that requested the token.

          - `Azure object`

            Asserting party: the Azure subscription the organization is bound to.

            - `type: optional "azure"`

              default: azure

            - `subscription_id: string`

          - `Gcp object`

            Asserting party: the GCP project the organization is bound to.

            - `type: optional "gcp"`

              default: gcp

            - `project_number: string`

          - `Oidc object`

            Asserting party: a customer-registered OIDC federation issuer.

            - `type: optional "oidc"`

              default: oidc

            - `issuer: optional string or null`

              The federation issuer's URL. Null when the presented credential failed verification.

        - `ip_address: optional string or null`

        - `subject: optional string or null`

          The provider's verified identifier for the caller; its form depends on the provider.

        - `user_agent: optional string or null`

      - `AttestedDeviceActor object`

        An attested mobile device authenticated via Apple App Attest.

        - `type: optional "attested_device_actor"`

          default: attested_device_actor

        - `external_client_id: string`

        - `kid_hash: string`

        - `ip_address: optional string or null`

        - `user_agent: optional string or null`

    - `message_id: string`

      The message as it appears in the receiving session's transcript, e.g. "csev_01HX...".

    - `sender_session_id: string`

      The session that sent the message, e.g. "cse_01HX...".

    - `target_session_id: string`

      The session that received the message, e.g. "cse_01HX...".

    - `id: optional string`

      Unique identifier for the activity e.g. 'activity_abcd1234'

    - `created_at: optional string`

      When this activity occurred.

      format: date-time

    - `organization_id: optional string or null`

      Organization ID this activity is associated with

    - `organization_uuid: optional string or null`

      Organization UUID where the activity occurred. Null when the activity is not tied to an organization (for example, login and logout events or calls to the Compliance API).

  - `CcrRoleChannelAssignmentDeleted object`

    CcrRoleChannelAssignmentDeleted is emitted when an org owner/admin removes an RBAC role's channel assignment row (the role reverts to granting zero channels).

    - `type: optional "ccr_role_channel_assignment_deleted"`

      default: ccr_role_channel_assignment_deleted

    - `actor: APIActor or UserActor or UnauthenticatedUserActor or 9 more`

      - `APIActor object`

        - `type: optional "api_actor"`

          default: api_actor

        - `api_key_id: string`

        - `ip_address: string`

        - `user_agent: string`

      - `UserActor object`

        - `type: optional "user_actor"`

          default: user_actor

        - `email_address: string`

          format: email

        - `ip_address: string`

        - `user_agent: string`

        - `user_id: string`

      - `UnauthenticatedUserActor object`

        - `type: optional "unauthenticated_user_actor"`

          default: unauthenticated_user_actor

        - `ip_address: string`

        - `user_agent: string`

        - `unauthenticated_email_address: optional string or null`

          format: email

      - `AnthropicActor object`

        - `type: optional "anthropic_actor"`

          default: anthropic_actor

        - `email_address: optional string or null`

          format: email

      - `SystemActor object`

        Automated background processing performed by Anthropic systems, acting
        without a user or customer credential.

        - `type: optional "system_actor"`

          default: system_actor

        - `service: optional string or null`

          Name of the automated process that performed the action, when known.

      - `AgentActor object`

        An agent acting under its own identity rather than a user's.

        - `type: optional "agent_actor"`

          default: agent_actor

        - `agent_id: string`

          The agent's ID, such as "cagt_01HX...".

      - `AdminAPIKeyActor object`

        - `type: optional "admin_api_key_actor"`

          default: admin_api_key_actor

        - `admin_api_key_id: string`

        - `ip_address: string`

        - `user_agent: string`

      - `ServiceAccountActor object`

        - `type: optional "service_account_actor"`

          default: service_account_actor

        - `ip_address: string`

        - `service_account_id: string`

        - `user_agent: string`

      - `ScimDirectorySyncActor object`

        - `type: optional "scim_directory_sync_actor"`

          default: scim_directory_sync_actor

        - `directory_id: string`

        - `workos_event_id: string`

        - `idp_connection_type: optional string or null`

      - `FederatedIdentityActor object`

        A federated external workload authenticated via a verified OIDC token.

        Carries the verified issuer, subject, and audience claims from the
        presented JWT.

        - `type: optional "federated_identity_actor"`

          default: federated_identity_actor

        - `issuer: string`

        - `subject: string`

        - `audience: optional array of string`

        - `ip_address: optional string or null`

        - `user_agent: optional string or null`

      - `FederatedActor object`

        An external identity asserted by a trusted provider — a cloud-provider
        gateway or a customer-registered federation issuer — acting without an
        Anthropic-provisioned account or service account.

        - `type: optional "federated_actor"`

          default: federated_actor

        - `provider: Aws or Azure or Gcp or Oidc`

          - `Aws object`

            Asserting party: the AWS account the organization is bound to.

            - `type: optional "aws"`

              default: aws

            - `account_id: string`

            - `signed_principal: string`

              The AWS-signed ARN of the IAM principal that requested the token.

          - `Azure object`

            Asserting party: the Azure subscription the organization is bound to.

            - `type: optional "azure"`

              default: azure

            - `subscription_id: string`

          - `Gcp object`

            Asserting party: the GCP project the organization is bound to.

            - `type: optional "gcp"`

              default: gcp

            - `project_number: string`

          - `Oidc object`

            Asserting party: a customer-registered OIDC federation issuer.

            - `type: optional "oidc"`

              default: oidc

            - `issuer: optional string or null`

              The federation issuer's URL. Null when the presented credential failed verification.

        - `ip_address: optional string or null`

        - `subject: optional string or null`

          The provider's verified identifier for the caller; its form depends on the provider.

        - `user_agent: optional string or null`

      - `AttestedDeviceActor object`

        An attested mobile device authenticated via Apple App Attest.

        - `type: optional "attested_device_actor"`

          default: attested_device_actor

        - `external_client_id: string`

        - `kid_hash: string`

        - `ip_address: optional string or null`

        - `user_agent: optional string or null`

    - `previous_channel_count: number`

      Number of (team, channel) pairs the role was assigned before deletion.

    - `role_id: string`

      Tagged ID of the role whose channel assignment was removed.

    - `id: optional string`

      Unique identifier for the activity e.g. 'activity_abcd1234'

    - `created_at: optional string`

      When this activity occurred.

      format: date-time

    - `organization_id: optional string or null`

      Organization ID this activity is associated with

    - `organization_uuid: optional string or null`

      Organization UUID where the activity occurred. Null when the activity is not tied to an organization (for example, login and logout events or calls to the Compliance API).

  - `CcrRoleChannelAssignmentUpdated object`

    CcrRoleChannelAssignmentUpdated is emitted when an org owner/admin sets or replaces the list of Slack channels an RBAC role's holders may configure via the delegated Claude-in-Slack channel-manage surface.

    - `type: optional "ccr_role_channel_assignment_updated"`

      default: ccr_role_channel_assignment_updated

    - `actor: APIActor or UserActor or UnauthenticatedUserActor or 9 more`

      - `APIActor object`

        - `type: optional "api_actor"`

          default: api_actor

        - `api_key_id: string`

        - `ip_address: string`

        - `user_agent: string`

      - `UserActor object`

        - `type: optional "user_actor"`

          default: user_actor

        - `email_address: string`

          format: email

        - `ip_address: string`

        - `user_agent: string`

        - `user_id: string`

      - `UnauthenticatedUserActor object`

        - `type: optional "unauthenticated_user_actor"`

          default: unauthenticated_user_actor

        - `ip_address: string`

        - `user_agent: string`

        - `unauthenticated_email_address: optional string or null`

          format: email

      - `AnthropicActor object`

        - `type: optional "anthropic_actor"`

          default: anthropic_actor

        - `email_address: optional string or null`

          format: email

      - `SystemActor object`

        Automated background processing performed by Anthropic systems, acting
        without a user or customer credential.

        - `type: optional "system_actor"`

          default: system_actor

        - `service: optional string or null`

          Name of the automated process that performed the action, when known.

      - `AgentActor object`

        An agent acting under its own identity rather than a user's.

        - `type: optional "agent_actor"`

          default: agent_actor

        - `agent_id: string`

          The agent's ID, such as "cagt_01HX...".

      - `AdminAPIKeyActor object`

        - `type: optional "admin_api_key_actor"`

          default: admin_api_key_actor

        - `admin_api_key_id: string`

        - `ip_address: string`

        - `user_agent: string`

      - `ServiceAccountActor object`

        - `type: optional "service_account_actor"`

          default: service_account_actor

        - `ip_address: string`

        - `service_account_id: string`

        - `user_agent: string`

      - `ScimDirectorySyncActor object`

        - `type: optional "scim_directory_sync_actor"`

          default: scim_directory_sync_actor

        - `directory_id: string`

        - `workos_event_id: string`

        - `idp_connection_type: optional string or null`

      - `FederatedIdentityActor object`

        A federated external workload authenticated via a verified OIDC token.

        Carries the verified issuer, subject, and audience claims from the
        presented JWT.

        - `type: optional "federated_identity_actor"`

          default: federated_identity_actor

        - `issuer: string`

        - `subject: string`

        - `audience: optional array of string`

        - `ip_address: optional string or null`

        - `user_agent: optional string or null`

      - `FederatedActor object`

        An external identity asserted by a trusted provider — a cloud-provider
        gateway or a customer-registered federation issuer — acting without an
        Anthropic-provisioned account or service account.

        - `type: optional "federated_actor"`

          default: federated_actor

        - `provider: Aws or Azure or Gcp or Oidc`

          - `Aws object`

            Asserting party: the AWS account the organization is bound to.

            - `type: optional "aws"`

              default: aws

            - `account_id: string`

            - `signed_principal: string`

              The AWS-signed ARN of the IAM principal that requested the token.

          - `Azure object`

            Asserting party: the Azure subscription the organization is bound to.

            - `type: optional "azure"`

              default: azure

            - `subscription_id: string`

          - `Gcp object`

            Asserting party: the GCP project the organization is bound to.

            - `type: optional "gcp"`

              default: gcp

            - `project_number: string`

          - `Oidc object`

            Asserting party: a customer-registered OIDC federation issuer.

            - `type: optional "oidc"`

              default: oidc

            - `issuer: optional string or null`

              The federation issuer's URL. Null when the presented credential failed verification.

        - `ip_address: optional string or null`

        - `subject: optional string or null`

          The provider's verified identifier for the caller; its form depends on the provider.

        - `user_agent: optional string or null`

      - `AttestedDeviceActor object`

        An attested mobile device authenticated via Apple App Attest.

        - `type: optional "attested_device_actor"`

          default: attested_device_actor

        - `external_client_id: string`

        - `kid_hash: string`

        - `ip_address: optional string or null`

        - `user_agent: optional string or null`

    - `channel_count: number`

      Number of channels assigned after the write.

    - `previous_channel_count: number`

      Number of channels assigned before the write.

    - `role_id: string`

      Tagged ID of the role whose channel assignment was written.

    - `id: optional string`

      Unique identifier for the activity e.g. 'activity_abcd1234'

    - `agent_ids: optional array of string`

      The channel-silo agents (cagt_...) assigned after the write. Capped at 100 entries; channel_count carries the uncapped total.

    - `created_at: optional string`

      When this activity occurred.

      format: date-time

    - `organization_id: optional string or null`

      Organization ID this activity is associated with

    - `organization_uuid: optional string or null`

      Organization UUID where the activity occurred. Null when the activity is not tied to an organization (for example, login and logout events or calls to the Compliance API).

  - `CcrRoutineTagsUpdated object`

    The tags on a Claude Code routine (also called a scheduled task in the apps) were changed: a value was set or changed for some tag keys, or removed for others.

    - `type: optional "ccr_routine_tags_updated"`

      default: ccr_routine_tags_updated

    - `actor: APIActor or UserActor or UnauthenticatedUserActor or 9 more`

      - `APIActor object`

        - `type: optional "api_actor"`

          default: api_actor

        - `api_key_id: string`

        - `ip_address: string`

        - `user_agent: string`

      - `UserActor object`

        - `type: optional "user_actor"`

          default: user_actor

        - `email_address: string`

          format: email

        - `ip_address: string`

        - `user_agent: string`

        - `user_id: string`

      - `UnauthenticatedUserActor object`

        - `type: optional "unauthenticated_user_actor"`

          default: unauthenticated_user_actor

        - `ip_address: string`

        - `user_agent: string`

        - `unauthenticated_email_address: optional string or null`

          format: email

      - `AnthropicActor object`

        - `type: optional "anthropic_actor"`

          default: anthropic_actor

        - `email_address: optional string or null`

          format: email

      - `SystemActor object`

        Automated background processing performed by Anthropic systems, acting
        without a user or customer credential.

        - `type: optional "system_actor"`

          default: system_actor

        - `service: optional string or null`

          Name of the automated process that performed the action, when known.

      - `AgentActor object`

        An agent acting under its own identity rather than a user's.

        - `type: optional "agent_actor"`

          default: agent_actor

        - `agent_id: string`

          The agent's ID, such as "cagt_01HX...".

      - `AdminAPIKeyActor object`

        - `type: optional "admin_api_key_actor"`

          default: admin_api_key_actor

        - `admin_api_key_id: string`

        - `ip_address: string`

        - `user_agent: string`

      - `ServiceAccountActor object`

        - `type: optional "service_account_actor"`

          default: service_account_actor

        - `ip_address: string`

        - `service_account_id: string`

        - `user_agent: string`

      - `ScimDirectorySyncActor object`

        - `type: optional "scim_directory_sync_actor"`

          default: scim_directory_sync_actor

        - `directory_id: string`

        - `workos_event_id: string`

        - `idp_connection_type: optional string or null`

      - `FederatedIdentityActor object`

        A federated external workload authenticated via a verified OIDC token.

        Carries the verified issuer, subject, and audience claims from the
        presented JWT.

        - `type: optional "federated_identity_actor"`

          default: federated_identity_actor

        - `issuer: string`

        - `subject: string`

        - `audience: optional array of string`

        - `ip_address: optional string or null`

        - `user_agent: optional string or null`

      - `FederatedActor object`

        An external identity asserted by a trusted provider — a cloud-provider
        gateway or a customer-registered federation issuer — acting without an
        Anthropic-provisioned account or service account.

        - `type: optional "federated_actor"`

          default: federated_actor

        - `provider: Aws or Azure or Gcp or Oidc`

          - `Aws object`

            Asserting party: the AWS account the organization is bound to.

            - `type: optional "aws"`

              default: aws

            - `account_id: string`

            - `signed_principal: string`

              The AWS-signed ARN of the IAM principal that requested the token.

          - `Azure object`

            Asserting party: the Azure subscription the organization is bound to.

            - `type: optional "azure"`

              default: azure

            - `subscription_id: string`

          - `Gcp object`

            Asserting party: the GCP project the organization is bound to.

            - `type: optional "gcp"`

              default: gcp

            - `project_number: string`

          - `Oidc object`

            Asserting party: a customer-registered OIDC federation issuer.

            - `type: optional "oidc"`

              default: oidc

            - `issuer: optional string or null`

              The federation issuer's URL. Null when the presented credential failed verification.

        - `ip_address: optional string or null`

        - `subject: optional string or null`

          The provider's verified identifier for the caller; its form depends on the provider.

        - `user_agent: optional string or null`

      - `AttestedDeviceActor object`

        An attested mobile device authenticated via Apple App Attest.

        - `type: optional "attested_device_actor"`

          default: attested_device_actor

        - `external_client_id: string`

        - `kid_hash: string`

        - `ip_address: optional string or null`

        - `user_agent: optional string or null`

    - `scheduled_task_id: string`

      The routine, e.g. "trig_01HX...".

    - `id: optional string`

      Unique identifier for the activity e.g. 'activity_abcd1234'

    - `created_at: optional string`

      When this activity occurred.

      format: date-time

    - `organization_id: optional string or null`

      Organization ID this activity is associated with

    - `organization_uuid: optional string or null`

      Organization UUID where the activity occurred. Null when the activity is not tied to an organization (for example, login and logout events or calls to the Compliance API).

    - `removed_claude_project_tag_key_ids: optional array of string`

      Tagged IDs of the tag keys whose value was removed from the routine.

    - `set_claude_project_tag_key_ids: optional array of string`

      Tagged IDs of the tag keys whose value on the routine was set or changed.

  - `CcrSessionCreated object`

    A Claude Code session was created. A session is one coding interaction with Claude.

    - `type: optional "ccr_session_created"`

      default: ccr_session_created

    - `actor: APIActor or UserActor or UnauthenticatedUserActor or 9 more`

      - `APIActor object`

        - `type: optional "api_actor"`

          default: api_actor

        - `api_key_id: string`

        - `ip_address: string`

        - `user_agent: string`

      - `UserActor object`

        - `type: optional "user_actor"`

          default: user_actor

        - `email_address: string`

          format: email

        - `ip_address: string`

        - `user_agent: string`

        - `user_id: string`

      - `UnauthenticatedUserActor object`

        - `type: optional "unauthenticated_user_actor"`

          default: unauthenticated_user_actor

        - `ip_address: string`

        - `user_agent: string`

        - `unauthenticated_email_address: optional string or null`

          format: email

      - `AnthropicActor object`

        - `type: optional "anthropic_actor"`

          default: anthropic_actor

        - `email_address: optional string or null`

          format: email

      - `SystemActor object`

        Automated background processing performed by Anthropic systems, acting
        without a user or customer credential.

        - `type: optional "system_actor"`

          default: system_actor

        - `service: optional string or null`

          Name of the automated process that performed the action, when known.

      - `AgentActor object`

        An agent acting under its own identity rather than a user's.

        - `type: optional "agent_actor"`

          default: agent_actor

        - `agent_id: string`

          The agent's ID, such as "cagt_01HX...".

      - `AdminAPIKeyActor object`

        - `type: optional "admin_api_key_actor"`

          default: admin_api_key_actor

        - `admin_api_key_id: string`

        - `ip_address: string`

        - `user_agent: string`

      - `ServiceAccountActor object`

        - `type: optional "service_account_actor"`

          default: service_account_actor

        - `ip_address: string`

        - `service_account_id: string`

        - `user_agent: string`

      - `ScimDirectorySyncActor object`

        - `type: optional "scim_directory_sync_actor"`

          default: scim_directory_sync_actor

        - `directory_id: string`

        - `workos_event_id: string`

        - `idp_connection_type: optional string or null`

      - `FederatedIdentityActor object`

        A federated external workload authenticated via a verified OIDC token.

        Carries the verified issuer, subject, and audience claims from the
        presented JWT.

        - `type: optional "federated_identity_actor"`

          default: federated_identity_actor

        - `issuer: string`

        - `subject: string`

        - `audience: optional array of string`

        - `ip_address: optional string or null`

        - `user_agent: optional string or null`

      - `FederatedActor object`

        An external identity asserted by a trusted provider — a cloud-provider
        gateway or a customer-registered federation issuer — acting without an
        Anthropic-provisioned account or service account.

        - `type: optional "federated_actor"`

          default: federated_actor

        - `provider: Aws or Azure or Gcp or Oidc`

          - `Aws object`

            Asserting party: the AWS account the organization is bound to.

            - `type: optional "aws"`

              default: aws

            - `account_id: string`

            - `signed_principal: string`

              The AWS-signed ARN of the IAM principal that requested the token.

          - `Azure object`

            Asserting party: the Azure subscription the organization is bound to.

            - `type: optional "azure"`

              default: azure

            - `subscription_id: string`

          - `Gcp object`

            Asserting party: the GCP project the organization is bound to.

            - `type: optional "gcp"`

              default: gcp

            - `project_number: string`

          - `Oidc object`

            Asserting party: a customer-registered OIDC federation issuer.

            - `type: optional "oidc"`

              default: oidc

            - `issuer: optional string or null`

              The federation issuer's URL. Null when the presented credential failed verification.

        - `ip_address: optional string or null`

        - `subject: optional string or null`

          The provider's verified identifier for the caller; its form depends on the provider.

        - `user_agent: optional string or null`

      - `AttestedDeviceActor object`

        An attested mobile device authenticated via Apple App Attest.

        - `type: optional "attested_device_actor"`

          default: attested_device_actor

        - `external_client_id: string`

        - `kid_hash: string`

        - `ip_address: optional string or null`

        - `user_agent: optional string or null`

    - `session_id: string`

      The session that was created, e.g. "cse_01HX...".

    - `id: optional string`

      Unique identifier for the activity e.g. 'activity_abcd1234'

    - `agent_id: optional string or null`

      The Claude Code agent attached to the session, e.g. "cagt_01HX...". Omitted when the session was created without an agent.

    - `claude_project_id: optional string or null`

      The Claude project named when the session was created, e.g. "claude_proj_01HX...". Omitted when none was named then.

    - `created_at: optional string`

      When this activity occurred.

      format: date-time

    - `organization_id: optional string or null`

      Organization ID this activity is associated with

    - `organization_uuid: optional string or null`

      Organization UUID where the activity occurred. Null when the activity is not tied to an organization (for example, login and logout events or calls to the Compliance API).

    - `runner_pool_id: optional string or null`

      The self-hosted runner pool the session was created on, e.g. "ccpool_01HX...". Null when the session was not created on a self-hosted runner pool, when its pool is not known, and on events recorded before this field was introduced.

  - `CcrSessionDeleted object`

    A Claude Code session was deleted.

    - `type: optional "ccr_session_deleted"`

      default: ccr_session_deleted

    - `actor: APIActor or UserActor or UnauthenticatedUserActor or 9 more`

      - `APIActor object`

        - `type: optional "api_actor"`

          default: api_actor

        - `api_key_id: string`

        - `ip_address: string`

        - `user_agent: string`

      - `UserActor object`

        - `type: optional "user_actor"`

          default: user_actor

        - `email_address: string`

          format: email

        - `ip_address: string`

        - `user_agent: string`

        - `user_id: string`

      - `UnauthenticatedUserActor object`

        - `type: optional "unauthenticated_user_actor"`

          default: unauthenticated_user_actor

        - `ip_address: string`

        - `user_agent: string`

        - `unauthenticated_email_address: optional string or null`

          format: email

      - `AnthropicActor object`

        - `type: optional "anthropic_actor"`

          default: anthropic_actor

        - `email_address: optional string or null`

          format: email

      - `SystemActor object`

        Automated background processing performed by Anthropic systems, acting
        without a user or customer credential.

        - `type: optional "system_actor"`

          default: system_actor

        - `service: optional string or null`

          Name of the automated process that performed the action, when known.

      - `AgentActor object`

        An agent acting under its own identity rather than a user's.

        - `type: optional "agent_actor"`

          default: agent_actor

        - `agent_id: string`

          The agent's ID, such as "cagt_01HX...".

      - `AdminAPIKeyActor object`

        - `type: optional "admin_api_key_actor"`

          default: admin_api_key_actor

        - `admin_api_key_id: string`

        - `ip_address: string`

        - `user_agent: string`

      - `ServiceAccountActor object`

        - `type: optional "service_account_actor"`

          default: service_account_actor

        - `ip_address: string`

        - `service_account_id: string`

        - `user_agent: string`

      - `ScimDirectorySyncActor object`

        - `type: optional "scim_directory_sync_actor"`

          default: scim_directory_sync_actor

        - `directory_id: string`

        - `workos_event_id: string`

        - `idp_connection_type: optional string or null`

      - `FederatedIdentityActor object`

        A federated external workload authenticated via a verified OIDC token.

        Carries the verified issuer, subject, and audience claims from the
        presented JWT.

        - `type: optional "federated_identity_actor"`

          default: federated_identity_actor

        - `issuer: string`

        - `subject: string`

        - `audience: optional array of string`

        - `ip_address: optional string or null`

        - `user_agent: optional string or null`

      - `FederatedActor object`

        An external identity asserted by a trusted provider — a cloud-provider
        gateway or a customer-registered federation issuer — acting without an
        Anthropic-provisioned account or service account.

        - `type: optional "federated_actor"`

          default: federated_actor

        - `provider: Aws or Azure or Gcp or Oidc`

          - `Aws object`

            Asserting party: the AWS account the organization is bound to.

            - `type: optional "aws"`

              default: aws

            - `account_id: string`

            - `signed_principal: string`

              The AWS-signed ARN of the IAM principal that requested the token.

          - `Azure object`

            Asserting party: the Azure subscription the organization is bound to.

            - `type: optional "azure"`

              default: azure

            - `subscription_id: string`

          - `Gcp object`

            Asserting party: the GCP project the organization is bound to.

            - `type: optional "gcp"`

              default: gcp

            - `project_number: string`

          - `Oidc object`

            Asserting party: a customer-registered OIDC federation issuer.

            - `type: optional "oidc"`

              default: oidc

            - `issuer: optional string or null`

              The federation issuer's URL. Null when the presented credential failed verification.

        - `ip_address: optional string or null`

        - `subject: optional string or null`

          The provider's verified identifier for the caller; its form depends on the provider.

        - `user_agent: optional string or null`

      - `AttestedDeviceActor object`

        An attested mobile device authenticated via Apple App Attest.

        - `type: optional "attested_device_actor"`

          default: attested_device_actor

        - `external_client_id: string`

        - `kid_hash: string`

        - `ip_address: optional string or null`

        - `user_agent: optional string or null`

    - `session_id: string`

      The session that was deleted, e.g. "cse_01HX...".

    - `id: optional string`

      Unique identifier for the activity e.g. 'activity_abcd1234'

    - `created_at: optional string`

      When this activity occurred.

      format: date-time

    - `organization_id: optional string or null`

      Organization ID this activity is associated with

    - `organization_uuid: optional string or null`

      Organization UUID where the activity occurred. Null when the activity is not tied to an organization (for example, login and logout events or calls to the Compliance API).

    - `runner_pool_id: optional string or null`

      The self-hosted runner pool the session was on when it was deleted, e.g. "ccpool_01HX...". Null when the session was not on a self-hosted runner pool, when its pool is not known, and on events recorded before this field was introduced.

  - `CcrSessionFeedbackSubmitted object`

    A user sent feedback on a Claude Code session to Anthropic with part of the session's transcript, or with the ID of a model response in it; not every such report produces this activity.

    - `type: optional "ccr_session_feedback_submitted"`

      default: ccr_session_feedback_submitted

    - `actor: APIActor or UserActor or UnauthenticatedUserActor or 9 more`

      - `APIActor object`

        - `type: optional "api_actor"`

          default: api_actor

        - `api_key_id: string`

        - `ip_address: string`

        - `user_agent: string`

      - `UserActor object`

        - `type: optional "user_actor"`

          default: user_actor

        - `email_address: string`

          format: email

        - `ip_address: string`

        - `user_agent: string`

        - `user_id: string`

      - `UnauthenticatedUserActor object`

        - `type: optional "unauthenticated_user_actor"`

          default: unauthenticated_user_actor

        - `ip_address: string`

        - `user_agent: string`

        - `unauthenticated_email_address: optional string or null`

          format: email

      - `AnthropicActor object`

        - `type: optional "anthropic_actor"`

          default: anthropic_actor

        - `email_address: optional string or null`

          format: email

      - `SystemActor object`

        Automated background processing performed by Anthropic systems, acting
        without a user or customer credential.

        - `type: optional "system_actor"`

          default: system_actor

        - `service: optional string or null`

          Name of the automated process that performed the action, when known.

      - `AgentActor object`

        An agent acting under its own identity rather than a user's.

        - `type: optional "agent_actor"`

          default: agent_actor

        - `agent_id: string`

          The agent's ID, such as "cagt_01HX...".

      - `AdminAPIKeyActor object`

        - `type: optional "admin_api_key_actor"`

          default: admin_api_key_actor

        - `admin_api_key_id: string`

        - `ip_address: string`

        - `user_agent: string`

      - `ServiceAccountActor object`

        - `type: optional "service_account_actor"`

          default: service_account_actor

        - `ip_address: string`

        - `service_account_id: string`

        - `user_agent: string`

      - `ScimDirectorySyncActor object`

        - `type: optional "scim_directory_sync_actor"`

          default: scim_directory_sync_actor

        - `directory_id: string`

        - `workos_event_id: string`

        - `idp_connection_type: optional string or null`

      - `FederatedIdentityActor object`

        A federated external workload authenticated via a verified OIDC token.

        Carries the verified issuer, subject, and audience claims from the
        presented JWT.

        - `type: optional "federated_identity_actor"`

          default: federated_identity_actor

        - `issuer: string`

        - `subject: string`

        - `audience: optional array of string`

        - `ip_address: optional string or null`

        - `user_agent: optional string or null`

      - `FederatedActor object`

        An external identity asserted by a trusted provider — a cloud-provider
        gateway or a customer-registered federation issuer — acting without an
        Anthropic-provisioned account or service account.

        - `type: optional "federated_actor"`

          default: federated_actor

        - `provider: Aws or Azure or Gcp or Oidc`

          - `Aws object`

            Asserting party: the AWS account the organization is bound to.

            - `type: optional "aws"`

              default: aws

            - `account_id: string`

            - `signed_principal: string`

              The AWS-signed ARN of the IAM principal that requested the token.

          - `Azure object`

            Asserting party: the Azure subscription the organization is bound to.

            - `type: optional "azure"`

              default: azure

            - `subscription_id: string`

          - `Gcp object`

            Asserting party: the GCP project the organization is bound to.

            - `type: optional "gcp"`

              default: gcp

            - `project_number: string`

          - `Oidc object`

            Asserting party: a customer-registered OIDC federation issuer.

            - `type: optional "oidc"`

              default: oidc

            - `issuer: optional string or null`

              The federation issuer's URL. Null when the presented credential failed verification.

        - `ip_address: optional string or null`

        - `subject: optional string or null`

          The provider's verified identifier for the caller; its form depends on the provider.

        - `user_agent: optional string or null`

      - `AttestedDeviceActor object`

        An attested mobile device authenticated via Apple App Attest.

        - `type: optional "attested_device_actor"`

          default: attested_device_actor

        - `external_client_id: string`

        - `kid_hash: string`

        - `ip_address: optional string or null`

        - `user_agent: optional string or null`

    - `session_id: string`

      The session that the feedback is about, e.g. "cse_01HX...".

    - `id: optional string`

      Unique identifier for the activity e.g. 'activity_abcd1234'

    - `created_at: optional string`

      When this activity occurred.

      format: date-time

    - `organization_id: optional string or null`

      Organization ID this activity is associated with

    - `organization_uuid: optional string or null`

      Organization UUID where the activity occurred. Null when the activity is not tied to an organization (for example, login and logout events or calls to the Compliance API).

  - `CcrSessionFileAdded object`

    A user added a file to a Claude Code session; not every file added to a session produces this activity.

    - `type: optional "ccr_session_file_added"`

      default: ccr_session_file_added

    - `actor: APIActor or UserActor or UnauthenticatedUserActor or 9 more`

      - `APIActor object`

        - `type: optional "api_actor"`

          default: api_actor

        - `api_key_id: string`

        - `ip_address: string`

        - `user_agent: string`

      - `UserActor object`

        - `type: optional "user_actor"`

          default: user_actor

        - `email_address: string`

          format: email

        - `ip_address: string`

        - `user_agent: string`

        - `user_id: string`

      - `UnauthenticatedUserActor object`

        - `type: optional "unauthenticated_user_actor"`

          default: unauthenticated_user_actor

        - `ip_address: string`

        - `user_agent: string`

        - `unauthenticated_email_address: optional string or null`

          format: email

      - `AnthropicActor object`

        - `type: optional "anthropic_actor"`

          default: anthropic_actor

        - `email_address: optional string or null`

          format: email

      - `SystemActor object`

        Automated background processing performed by Anthropic systems, acting
        without a user or customer credential.

        - `type: optional "system_actor"`

          default: system_actor

        - `service: optional string or null`

          Name of the automated process that performed the action, when known.

      - `AgentActor object`

        An agent acting under its own identity rather than a user's.

        - `type: optional "agent_actor"`

          default: agent_actor

        - `agent_id: string`

          The agent's ID, such as "cagt_01HX...".

      - `AdminAPIKeyActor object`

        - `type: optional "admin_api_key_actor"`

          default: admin_api_key_actor

        - `admin_api_key_id: string`

        - `ip_address: string`

        - `user_agent: string`

      - `ServiceAccountActor object`

        - `type: optional "service_account_actor"`

          default: service_account_actor

        - `ip_address: string`

        - `service_account_id: string`

        - `user_agent: string`

      - `ScimDirectorySyncActor object`

        - `type: optional "scim_directory_sync_actor"`

          default: scim_directory_sync_actor

        - `directory_id: string`

        - `workos_event_id: string`

        - `idp_connection_type: optional string or null`

      - `FederatedIdentityActor object`

        A federated external workload authenticated via a verified OIDC token.

        Carries the verified issuer, subject, and audience claims from the
        presented JWT.

        - `type: optional "federated_identity_actor"`

          default: federated_identity_actor

        - `issuer: string`

        - `subject: string`

        - `audience: optional array of string`

        - `ip_address: optional string or null`

        - `user_agent: optional string or null`

      - `FederatedActor object`

        An external identity asserted by a trusted provider — a cloud-provider
        gateway or a customer-registered federation issuer — acting without an
        Anthropic-provisioned account or service account.

        - `type: optional "federated_actor"`

          default: federated_actor

        - `provider: Aws or Azure or Gcp or Oidc`

          - `Aws object`

            Asserting party: the AWS account the organization is bound to.

            - `type: optional "aws"`

              default: aws

            - `account_id: string`

            - `signed_principal: string`

              The AWS-signed ARN of the IAM principal that requested the token.

          - `Azure object`

            Asserting party: the Azure subscription the organization is bound to.

            - `type: optional "azure"`

              default: azure

            - `subscription_id: string`

          - `Gcp object`

            Asserting party: the GCP project the organization is bound to.

            - `type: optional "gcp"`

              default: gcp

            - `project_number: string`

          - `Oidc object`

            Asserting party: a customer-registered OIDC federation issuer.

            - `type: optional "oidc"`

              default: oidc

            - `issuer: optional string or null`

              The federation issuer's URL. Null when the presented credential failed verification.

        - `ip_address: optional string or null`

        - `subject: optional string or null`

          The provider's verified identifier for the caller; its form depends on the provider.

        - `user_agent: optional string or null`

      - `AttestedDeviceActor object`

        An attested mobile device authenticated via Apple App Attest.

        - `type: optional "attested_device_actor"`

          default: attested_device_actor

        - `external_client_id: string`

        - `kid_hash: string`

        - `ip_address: optional string or null`

        - `user_agent: optional string or null`

    - `session_id: string`

      The session that the file was added to, e.g. "cse_01HX...".

    - `id: optional string`

      Unique identifier for the activity e.g. 'activity_abcd1234'

    - `created_at: optional string`

      When this activity occurred.

      format: date-time

    - `file_id: optional string or null`

      The Files API file that was added, e.g. "file_01HX...". The platform_file_uploaded activity for this file carries the same ID. Omitted when the file was not uploaded through the Files API.

    - `organization_id: optional string or null`

      Organization ID this activity is associated with

    - `organization_uuid: optional string or null`

      Organization UUID where the activity occurred. Null when the activity is not tied to an organization (for example, login and logout events or calls to the Compliance API).

    - `size_bytes: optional number or null`

      Size of the file in bytes. Omitted if it is not known.

  - `CcrSessionTagsUpdated object`

    The tags on a Claude Code session were changed: a value was set or changed for some tag keys, or removed for others.

    - `type: optional "ccr_session_tags_updated"`

      default: ccr_session_tags_updated

    - `actor: APIActor or UserActor or UnauthenticatedUserActor or 9 more`

      - `APIActor object`

        - `type: optional "api_actor"`

          default: api_actor

        - `api_key_id: string`

        - `ip_address: string`

        - `user_agent: string`

      - `UserActor object`

        - `type: optional "user_actor"`

          default: user_actor

        - `email_address: string`

          format: email

        - `ip_address: string`

        - `user_agent: string`

        - `user_id: string`

      - `UnauthenticatedUserActor object`

        - `type: optional "unauthenticated_user_actor"`

          default: unauthenticated_user_actor

        - `ip_address: string`

        - `user_agent: string`

        - `unauthenticated_email_address: optional string or null`

          format: email

      - `AnthropicActor object`

        - `type: optional "anthropic_actor"`

          default: anthropic_actor

        - `email_address: optional string or null`

          format: email

      - `SystemActor object`

        Automated background processing performed by Anthropic systems, acting
        without a user or customer credential.

        - `type: optional "system_actor"`

          default: system_actor

        - `service: optional string or null`

          Name of the automated process that performed the action, when known.

      - `AgentActor object`

        An agent acting under its own identity rather than a user's.

        - `type: optional "agent_actor"`

          default: agent_actor

        - `agent_id: string`

          The agent's ID, such as "cagt_01HX...".

      - `AdminAPIKeyActor object`

        - `type: optional "admin_api_key_actor"`

          default: admin_api_key_actor

        - `admin_api_key_id: string`

        - `ip_address: string`

        - `user_agent: string`

      - `ServiceAccountActor object`

        - `type: optional "service_account_actor"`

          default: service_account_actor

        - `ip_address: string`

        - `service_account_id: string`

        - `user_agent: string`

      - `ScimDirectorySyncActor object`

        - `type: optional "scim_directory_sync_actor"`

          default: scim_directory_sync_actor

        - `directory_id: string`

        - `workos_event_id: string`

        - `idp_connection_type: optional string or null`

      - `FederatedIdentityActor object`

        A federated external workload authenticated via a verified OIDC token.

        Carries the verified issuer, subject, and audience claims from the
        presented JWT.

        - `type: optional "federated_identity_actor"`

          default: federated_identity_actor

        - `issuer: string`

        - `subject: string`

        - `audience: optional array of string`

        - `ip_address: optional string or null`

        - `user_agent: optional string or null`

      - `FederatedActor object`

        An external identity asserted by a trusted provider — a cloud-provider
        gateway or a customer-registered federation issuer — acting without an
        Anthropic-provisioned account or service account.

        - `type: optional "federated_actor"`

          default: federated_actor

        - `provider: Aws or Azure or Gcp or Oidc`

          - `Aws object`

            Asserting party: the AWS account the organization is bound to.

            - `type: optional "aws"`

              default: aws

            - `account_id: string`

            - `signed_principal: string`

              The AWS-signed ARN of the IAM principal that requested the token.

          - `Azure object`

            Asserting party: the Azure subscription the organization is bound to.

            - `type: optional "azure"`

              default: azure

            - `subscription_id: string`

          - `Gcp object`

            Asserting party: the GCP project the organization is bound to.

            - `type: optional "gcp"`

              default: gcp

            - `project_number: string`

          - `Oidc object`

            Asserting party: a customer-registered OIDC federation issuer.

            - `type: optional "oidc"`

              default: oidc

            - `issuer: optional string or null`

              The federation issuer's URL. Null when the presented credential failed verification.

        - `ip_address: optional string or null`

        - `subject: optional string or null`

          The provider's verified identifier for the caller; its form depends on the provider.

        - `user_agent: optional string or null`

      - `AttestedDeviceActor object`

        An attested mobile device authenticated via Apple App Attest.

        - `type: optional "attested_device_actor"`

          default: attested_device_actor

        - `external_client_id: string`

        - `kid_hash: string`

        - `ip_address: optional string or null`

        - `user_agent: optional string or null`

    - `session_id: string`

      The session, e.g. "cse_01HX...".

    - `id: optional string`

      Unique identifier for the activity e.g. 'activity_abcd1234'

    - `created_at: optional string`

      When this activity occurred.

      format: date-time

    - `organization_id: optional string or null`

      Organization ID this activity is associated with

    - `organization_uuid: optional string or null`

      Organization UUID where the activity occurred. Null when the activity is not tied to an organization (for example, login and logout events or calls to the Compliance API).

    - `removed_claude_project_tag_key_ids: optional array of string`

      Tagged IDs of the tag keys whose value was removed from the session.

    - `set_claude_project_tag_key_ids: optional array of string`

      Tagged IDs of the tag keys whose value on the session was set or changed.

  - `CcrSessionUpdated object`

    A Claude Code session's settings were updated.

    - `type: optional "ccr_session_updated"`

      default: ccr_session_updated

    - `actor: APIActor or UserActor or UnauthenticatedUserActor or 9 more`

      - `APIActor object`

        - `type: optional "api_actor"`

          default: api_actor

        - `api_key_id: string`

        - `ip_address: string`

        - `user_agent: string`

      - `UserActor object`

        - `type: optional "user_actor"`

          default: user_actor

        - `email_address: string`

          format: email

        - `ip_address: string`

        - `user_agent: string`

        - `user_id: string`

      - `UnauthenticatedUserActor object`

        - `type: optional "unauthenticated_user_actor"`

          default: unauthenticated_user_actor

        - `ip_address: string`

        - `user_agent: string`

        - `unauthenticated_email_address: optional string or null`

          format: email

      - `AnthropicActor object`

        - `type: optional "anthropic_actor"`

          default: anthropic_actor

        - `email_address: optional string or null`

          format: email

      - `SystemActor object`

        Automated background processing performed by Anthropic systems, acting
        without a user or customer credential.

        - `type: optional "system_actor"`

          default: system_actor

        - `service: optional string or null`

          Name of the automated process that performed the action, when known.

      - `AgentActor object`

        An agent acting under its own identity rather than a user's.

        - `type: optional "agent_actor"`

          default: agent_actor

        - `agent_id: string`

          The agent's ID, such as "cagt_01HX...".

      - `AdminAPIKeyActor object`

        - `type: optional "admin_api_key_actor"`

          default: admin_api_key_actor

        - `admin_api_key_id: string`

        - `ip_address: string`

        - `user_agent: string`

      - `ServiceAccountActor object`

        - `type: optional "service_account_actor"`

          default: service_account_actor

        - `ip_address: string`

        - `service_account_id: string`

        - `user_agent: string`

      - `ScimDirectorySyncActor object`

        - `type: optional "scim_directory_sync_actor"`

          default: scim_directory_sync_actor

        - `directory_id: string`

        - `workos_event_id: string`

        - `idp_connection_type: optional string or null`

      - `FederatedIdentityActor object`

        A federated external workload authenticated via a verified OIDC token.

        Carries the verified issuer, subject, and audience claims from the
        presented JWT.

        - `type: optional "federated_identity_actor"`

          default: federated_identity_actor

        - `issuer: string`

        - `subject: string`

        - `audience: optional array of string`

        - `ip_address: optional string or null`

        - `user_agent: optional string or null`

      - `FederatedActor object`

        An external identity asserted by a trusted provider — a cloud-provider
        gateway or a customer-registered federation issuer — acting without an
        Anthropic-provisioned account or service account.

        - `type: optional "federated_actor"`

          default: federated_actor

        - `provider: Aws or Azure or Gcp or Oidc`

          - `Aws object`

            Asserting party: the AWS account the organization is bound to.

            - `type: optional "aws"`

              default: aws

            - `account_id: string`

            - `signed_principal: string`

              The AWS-signed ARN of the IAM principal that requested the token.

          - `Azure object`

            Asserting party: the Azure subscription the organization is bound to.

            - `type: optional "azure"`

              default: azure

            - `subscription_id: string`

          - `Gcp object`

            Asserting party: the GCP project the organization is bound to.

            - `type: optional "gcp"`

              default: gcp

            - `project_number: string`

          - `Oidc object`

            Asserting party: a customer-registered OIDC federation issuer.

            - `type: optional "oidc"`

              default: oidc

            - `issuer: optional string or null`

              The federation issuer's URL. Null when the presented credential failed verification.

        - `ip_address: optional string or null`

        - `subject: optional string or null`

          The provider's verified identifier for the caller; its form depends on the provider.

        - `user_agent: optional string or null`

      - `AttestedDeviceActor object`

        An attested mobile device authenticated via Apple App Attest.

        - `type: optional "attested_device_actor"`

          default: attested_device_actor

        - `external_client_id: string`

        - `kid_hash: string`

        - `ip_address: optional string or null`

        - `user_agent: optional string or null`

    - `session_id: string`

      The session that was updated, e.g. "cse_01HX...".

    - `id: optional string`

      Unique identifier for the activity e.g. 'activity_abcd1234'

    - `created_at: optional string`

      When this activity occurred.

      format: date-time

    - `organization_id: optional string or null`

      Organization ID this activity is associated with

    - `organization_uuid: optional string or null`

      Organization UUID where the activity occurred. Null when the activity is not tied to an organization (for example, login and logout events or calls to the Compliance API).

    - `runner_pool_id: optional string or null`

      The self-hosted runner pool the session was on when it was updated, e.g. "ccpool_01HX...". Null when the session was not on a self-hosted runner pool, when its pool is not known, and on events recorded before this field was introduced.

    - `updated_fields: optional array of string`

      Names of the fields included in the update, e.g. "add_tags", "remove_tags".

  - `CcrSlackChannelJoined object`

    Claude's Slack app joined a public Slack channel at an organization administrator's request.

    - `type: optional "ccr_slack_channel_joined"`

      default: ccr_slack_channel_joined

    - `actor: APIActor or UserActor or UnauthenticatedUserActor or 9 more`

      - `APIActor object`

        - `type: optional "api_actor"`

          default: api_actor

        - `api_key_id: string`

        - `ip_address: string`

        - `user_agent: string`

      - `UserActor object`

        - `type: optional "user_actor"`

          default: user_actor

        - `email_address: string`

          format: email

        - `ip_address: string`

        - `user_agent: string`

        - `user_id: string`

      - `UnauthenticatedUserActor object`

        - `type: optional "unauthenticated_user_actor"`

          default: unauthenticated_user_actor

        - `ip_address: string`

        - `user_agent: string`

        - `unauthenticated_email_address: optional string or null`

          format: email

      - `AnthropicActor object`

        - `type: optional "anthropic_actor"`

          default: anthropic_actor

        - `email_address: optional string or null`

          format: email

      - `SystemActor object`

        Automated background processing performed by Anthropic systems, acting
        without a user or customer credential.

        - `type: optional "system_actor"`

          default: system_actor

        - `service: optional string or null`

          Name of the automated process that performed the action, when known.

      - `AgentActor object`

        An agent acting under its own identity rather than a user's.

        - `type: optional "agent_actor"`

          default: agent_actor

        - `agent_id: string`

          The agent's ID, such as "cagt_01HX...".

      - `AdminAPIKeyActor object`

        - `type: optional "admin_api_key_actor"`

          default: admin_api_key_actor

        - `admin_api_key_id: string`

        - `ip_address: string`

        - `user_agent: string`

      - `ServiceAccountActor object`

        - `type: optional "service_account_actor"`

          default: service_account_actor

        - `ip_address: string`

        - `service_account_id: string`

        - `user_agent: string`

      - `ScimDirectorySyncActor object`

        - `type: optional "scim_directory_sync_actor"`

          default: scim_directory_sync_actor

        - `directory_id: string`

        - `workos_event_id: string`

        - `idp_connection_type: optional string or null`

      - `FederatedIdentityActor object`

        A federated external workload authenticated via a verified OIDC token.

        Carries the verified issuer, subject, and audience claims from the
        presented JWT.

        - `type: optional "federated_identity_actor"`

          default: federated_identity_actor

        - `issuer: string`

        - `subject: string`

        - `audience: optional array of string`

        - `ip_address: optional string or null`

        - `user_agent: optional string or null`

      - `FederatedActor object`

        An external identity asserted by a trusted provider — a cloud-provider
        gateway or a customer-registered federation issuer — acting without an
        Anthropic-provisioned account or service account.

        - `type: optional "federated_actor"`

          default: federated_actor

        - `provider: Aws or Azure or Gcp or Oidc`

          - `Aws object`

            Asserting party: the AWS account the organization is bound to.

            - `type: optional "aws"`

              default: aws

            - `account_id: string`

            - `signed_principal: string`

              The AWS-signed ARN of the IAM principal that requested the token.

          - `Azure object`

            Asserting party: the Azure subscription the organization is bound to.

            - `type: optional "azure"`

              default: azure

            - `subscription_id: string`

          - `Gcp object`

            Asserting party: the GCP project the organization is bound to.

            - `type: optional "gcp"`

              default: gcp

            - `project_number: string`

          - `Oidc object`

            Asserting party: a customer-registered OIDC federation issuer.

            - `type: optional "oidc"`

              default: oidc

            - `issuer: optional string or null`

              The federation issuer's URL. Null when the presented credential failed verification.

        - `ip_address: optional string or null`

        - `subject: optional string or null`

          The provider's verified identifier for the caller; its form depends on the provider.

        - `user_agent: optional string or null`

      - `AttestedDeviceActor object`

        An attested mobile device authenticated via Apple App Attest.

        - `type: optional "attested_device_actor"`

          default: attested_device_actor

        - `external_client_id: string`

        - `kid_hash: string`

        - `ip_address: optional string or null`

        - `user_agent: optional string or null`

    - `slack_channel_id: string`

      The Slack channel the app joined, e.g. "C01ABC...".

    - `slack_team_id: string`

      The Slack workspace containing the channel, e.g. "T01ABC...".

    - `id: optional string`

      Unique identifier for the activity e.g. 'activity_abcd1234'

    - `created_at: optional string`

      When this activity occurred.

      format: date-time

    - `organization_id: optional string or null`

      Organization ID this activity is associated with

    - `organization_uuid: optional string or null`

      Organization UUID where the activity occurred. Null when the activity is not tied to an organization (for example, login and logout events or calls to the Compliance API).

  - `ClaudeChatSettingsUpdated object`

    User updated the settings for a conversation.

    - `type: optional "claude_chat_settings_updated"`

      default: claude_chat_settings_updated

    - `actor: APIActor or UserActor or UnauthenticatedUserActor or 9 more`

      - `APIActor object`

        - `type: optional "api_actor"`

          default: api_actor

        - `api_key_id: string`

        - `ip_address: string`

        - `user_agent: string`

      - `UserActor object`

        - `type: optional "user_actor"`

          default: user_actor

        - `email_address: string`

          format: email

        - `ip_address: string`

        - `user_agent: string`

        - `user_id: string`

      - `UnauthenticatedUserActor object`

        - `type: optional "unauthenticated_user_actor"`

          default: unauthenticated_user_actor

        - `ip_address: string`

        - `user_agent: string`

        - `unauthenticated_email_address: optional string or null`

          format: email

      - `AnthropicActor object`

        - `type: optional "anthropic_actor"`

          default: anthropic_actor

        - `email_address: optional string or null`

          format: email

      - `SystemActor object`

        Automated background processing performed by Anthropic systems, acting
        without a user or customer credential.

        - `type: optional "system_actor"`

          default: system_actor

        - `service: optional string or null`

          Name of the automated process that performed the action, when known.

      - `AgentActor object`

        An agent acting under its own identity rather than a user's.

        - `type: optional "agent_actor"`

          default: agent_actor

        - `agent_id: string`

          The agent's ID, such as "cagt_01HX...".

      - `AdminAPIKeyActor object`

        - `type: optional "admin_api_key_actor"`

          default: admin_api_key_actor

        - `admin_api_key_id: string`

        - `ip_address: string`

        - `user_agent: string`

      - `ServiceAccountActor object`

        - `type: optional "service_account_actor"`

          default: service_account_actor

        - `ip_address: string`

        - `service_account_id: string`

        - `user_agent: string`

      - `ScimDirectorySyncActor object`

        - `type: optional "scim_directory_sync_actor"`

          default: scim_directory_sync_actor

        - `directory_id: string`

        - `workos_event_id: string`

        - `idp_connection_type: optional string or null`

      - `FederatedIdentityActor object`

        A federated external workload authenticated via a verified OIDC token.

        Carries the verified issuer, subject, and audience claims from the
        presented JWT.

        - `type: optional "federated_identity_actor"`

          default: federated_identity_actor

        - `issuer: string`

        - `subject: string`

        - `audience: optional array of string`

        - `ip_address: optional string or null`

        - `user_agent: optional string or null`

      - `FederatedActor object`

        An external identity asserted by a trusted provider — a cloud-provider
        gateway or a customer-registered federation issuer — acting without an
        Anthropic-provisioned account or service account.

        - `type: optional "federated_actor"`

          default: federated_actor

        - `provider: Aws or Azure or Gcp or Oidc`

          - `Aws object`

            Asserting party: the AWS account the organization is bound to.

            - `type: optional "aws"`

              default: aws

            - `account_id: string`

            - `signed_principal: string`

              The AWS-signed ARN of the IAM principal that requested the token.

          - `Azure object`

            Asserting party: the Azure subscription the organization is bound to.

            - `type: optional "azure"`

              default: azure

            - `subscription_id: string`

          - `Gcp object`

            Asserting party: the GCP project the organization is bound to.

            - `type: optional "gcp"`

              default: gcp

            - `project_number: string`

          - `Oidc object`

            Asserting party: a customer-registered OIDC federation issuer.

            - `type: optional "oidc"`

              default: oidc

            - `issuer: optional string or null`

              The federation issuer's URL. Null when the presented credential failed verification.

        - `ip_address: optional string or null`

        - `subject: optional string or null`

          The provider's verified identifier for the caller; its form depends on the provider.

        - `user_agent: optional string or null`

      - `AttestedDeviceActor object`

        An attested mobile device authenticated via Apple App Attest.

        - `type: optional "attested_device_actor"`

          default: attested_device_actor

        - `external_client_id: string`

        - `kid_hash: string`

        - `ip_address: optional string or null`

        - `user_agent: optional string or null`

    - `claude_chat_id: string`

      Tagged ID of the conversation whose settings were updated, e.g. "claude_chat_01HX...".

    - `id: optional string`

      Unique identifier for the activity e.g. 'activity_abcd1234'

    - `claude_project_id: optional string or null`

      Project ID this chat belongs to, if any

    - `created_at: optional string`

      When this activity occurred.

      format: date-time

    - `organization_id: optional string or null`

      Organization ID this activity is associated with

    - `organization_uuid: optional string or null`

      Organization UUID where the activity occurred. Null when the activity is not tied to an organization (for example, login and logout events or calls to the Compliance API).

  - `ClaudeChatSnapshotCreated object`

    User created/shared a chat snapshot.

    - `type: optional "claude_chat_snapshot_created"`

      default: claude_chat_snapshot_created

    - `actor: APIActor or UserActor or UnauthenticatedUserActor or 9 more`

      - `APIActor object`

        - `type: optional "api_actor"`

          default: api_actor

        - `api_key_id: string`

        - `ip_address: string`

        - `user_agent: string`

      - `UserActor object`

        - `type: optional "user_actor"`

          default: user_actor

        - `email_address: string`

          format: email

        - `ip_address: string`

        - `user_agent: string`

        - `user_id: string`

      - `UnauthenticatedUserActor object`

        - `type: optional "unauthenticated_user_actor"`

          default: unauthenticated_user_actor

        - `ip_address: string`

        - `user_agent: string`

        - `unauthenticated_email_address: optional string or null`

          format: email

      - `AnthropicActor object`

        - `type: optional "anthropic_actor"`

          default: anthropic_actor

        - `email_address: optional string or null`

          format: email

      - `SystemActor object`

        Automated background processing performed by Anthropic systems, acting
        without a user or customer credential.

        - `type: optional "system_actor"`

          default: system_actor

        - `service: optional string or null`

          Name of the automated process that performed the action, when known.

      - `AgentActor object`

        An agent acting under its own identity rather than a user's.

        - `type: optional "agent_actor"`

          default: agent_actor

        - `agent_id: string`

          The agent's ID, such as "cagt_01HX...".

      - `AdminAPIKeyActor object`

        - `type: optional "admin_api_key_actor"`

          default: admin_api_key_actor

        - `admin_api_key_id: string`

        - `ip_address: string`

        - `user_agent: string`

      - `ServiceAccountActor object`

        - `type: optional "service_account_actor"`

          default: service_account_actor

        - `ip_address: string`

        - `service_account_id: string`

        - `user_agent: string`

      - `ScimDirectorySyncActor object`

        - `type: optional "scim_directory_sync_actor"`

          default: scim_directory_sync_actor

        - `directory_id: string`

        - `workos_event_id: string`

        - `idp_connection_type: optional string or null`

      - `FederatedIdentityActor object`

        A federated external workload authenticated via a verified OIDC token.

        Carries the verified issuer, subject, and audience claims from the
        presented JWT.

        - `type: optional "federated_identity_actor"`

          default: federated_identity_actor

        - `issuer: string`

        - `subject: string`

        - `audience: optional array of string`

        - `ip_address: optional string or null`

        - `user_agent: optional string or null`

      - `FederatedActor object`

        An external identity asserted by a trusted provider — a cloud-provider
        gateway or a customer-registered federation issuer — acting without an
        Anthropic-provisioned account or service account.

        - `type: optional "federated_actor"`

          default: federated_actor

        - `provider: Aws or Azure or Gcp or Oidc`

          - `Aws object`

            Asserting party: the AWS account the organization is bound to.

            - `type: optional "aws"`

              default: aws

            - `account_id: string`

            - `signed_principal: string`

              The AWS-signed ARN of the IAM principal that requested the token.

          - `Azure object`

            Asserting party: the Azure subscription the organization is bound to.

            - `type: optional "azure"`

              default: azure

            - `subscription_id: string`

          - `Gcp object`

            Asserting party: the GCP project the organization is bound to.

            - `type: optional "gcp"`

              default: gcp

            - `project_number: string`

          - `Oidc object`

            Asserting party: a customer-registered OIDC federation issuer.

            - `type: optional "oidc"`

              default: oidc

            - `issuer: optional string or null`

              The federation issuer's URL. Null when the presented credential failed verification.

        - `ip_address: optional string or null`

        - `subject: optional string or null`

          The provider's verified identifier for the caller; its form depends on the provider.

        - `user_agent: optional string or null`

      - `AttestedDeviceActor object`

        An attested mobile device authenticated via Apple App Attest.

        - `type: optional "attested_device_actor"`

          default: attested_device_actor

        - `external_client_id: string`

        - `kid_hash: string`

        - `ip_address: optional string or null`

        - `user_agent: optional string or null`

    - `claude_chat_id: string`

    - `claude_chat_snapshot_id: string`

    - `id: optional string`

      Unique identifier for the activity e.g. 'activity_abcd1234'

    - `created_at: optional string`

      When this activity occurred.

      format: date-time

    - `organization_id: optional string or null`

      Organization ID this activity is associated with

    - `organization_uuid: optional string or null`

      Organization UUID where the activity occurred. Null when the activity is not tied to an organization (for example, login and logout events or calls to the Compliance API).

  - `ClaudeChatSnapshotDeleted object`

    User deleted/unshared a chat snapshot.

    - `type: optional "claude_chat_snapshot_deleted"`

      default: claude_chat_snapshot_deleted

    - `actor: APIActor or UserActor or UnauthenticatedUserActor or 9 more`

      - `APIActor object`

        - `type: optional "api_actor"`

          default: api_actor

        - `api_key_id: string`

        - `ip_address: string`

        - `user_agent: string`

      - `UserActor object`

        - `type: optional "user_actor"`

          default: user_actor

        - `email_address: string`

          format: email

        - `ip_address: string`

        - `user_agent: string`

        - `user_id: string`

      - `UnauthenticatedUserActor object`

        - `type: optional "unauthenticated_user_actor"`

          default: unauthenticated_user_actor

        - `ip_address: string`

        - `user_agent: string`

        - `unauthenticated_email_address: optional string or null`

          format: email

      - `AnthropicActor object`

        - `type: optional "anthropic_actor"`

          default: anthropic_actor

        - `email_address: optional string or null`

          format: email

      - `SystemActor object`

        Automated background processing performed by Anthropic systems, acting
        without a user or customer credential.

        - `type: optional "system_actor"`

          default: system_actor

        - `service: optional string or null`

          Name of the automated process that performed the action, when known.

      - `AgentActor object`

        An agent acting under its own identity rather than a user's.

        - `type: optional "agent_actor"`

          default: agent_actor

        - `agent_id: string`

          The agent's ID, such as "cagt_01HX...".

      - `AdminAPIKeyActor object`

        - `type: optional "admin_api_key_actor"`

          default: admin_api_key_actor

        - `admin_api_key_id: string`

        - `ip_address: string`

        - `user_agent: string`

      - `ServiceAccountActor object`

        - `type: optional "service_account_actor"`

          default: service_account_actor

        - `ip_address: string`

        - `service_account_id: string`

        - `user_agent: string`

      - `ScimDirectorySyncActor object`

        - `type: optional "scim_directory_sync_actor"`

          default: scim_directory_sync_actor

        - `directory_id: string`

        - `workos_event_id: string`

        - `idp_connection_type: optional string or null`

      - `FederatedIdentityActor object`

        A federated external workload authenticated via a verified OIDC token.

        Carries the verified issuer, subject, and audience claims from the
        presented JWT.

        - `type: optional "federated_identity_actor"`

          default: federated_identity_actor

        - `issuer: string`

        - `subject: string`

        - `audience: optional array of string`

        - `ip_address: optional string or null`

        - `user_agent: optional string or null`

      - `FederatedActor object`

        An external identity asserted by a trusted provider — a cloud-provider
        gateway or a customer-registered federation issuer — acting without an
        Anthropic-provisioned account or service account.

        - `type: optional "federated_actor"`

          default: federated_actor

        - `provider: Aws or Azure or Gcp or Oidc`

          - `Aws object`

            Asserting party: the AWS account the organization is bound to.

            - `type: optional "aws"`

              default: aws

            - `account_id: string`

            - `signed_principal: string`

              The AWS-signed ARN of the IAM principal that requested the token.

          - `Azure object`

            Asserting party: the Azure subscription the organization is bound to.

            - `type: optional "azure"`

              default: azure

            - `subscription_id: string`

          - `Gcp object`

            Asserting party: the GCP project the organization is bound to.

            - `type: optional "gcp"`

              default: gcp

            - `project_number: string`

          - `Oidc object`

            Asserting party: a customer-registered OIDC federation issuer.

            - `type: optional "oidc"`

              default: oidc

            - `issuer: optional string or null`

              The federation issuer's URL. Null when the presented credential failed verification.

        - `ip_address: optional string or null`

        - `subject: optional string or null`

          The provider's verified identifier for the caller; its form depends on the provider.

        - `user_agent: optional string or null`

      - `AttestedDeviceActor object`

        An attested mobile device authenticated via Apple App Attest.

        - `type: optional "attested_device_actor"`

          default: attested_device_actor

        - `external_client_id: string`

        - `kid_hash: string`

        - `ip_address: optional string or null`

        - `user_agent: optional string or null`

    - `claude_chat_snapshot_id: string`

    - `id: optional string`

      Unique identifier for the activity e.g. 'activity_abcd1234'

    - `claude_chat_id: optional string or null`

    - `created_at: optional string`

      When this activity occurred.

      format: date-time

    - `organization_id: optional string or null`

      Organization ID this activity is associated with

    - `organization_uuid: optional string or null`

      Organization UUID where the activity occurred. Null when the activity is not tied to an organization (for example, login and logout events or calls to the Compliance API).

  - `ClaudeChatSnapshotViewed object`

    User viewed a chat snapshot (authenticated or public/unauthenticated).

    - `type: optional "claude_chat_snapshot_viewed"`

      default: claude_chat_snapshot_viewed

    - `actor: APIActor or UserActor or UnauthenticatedUserActor or 9 more`

      - `APIActor object`

        - `type: optional "api_actor"`

          default: api_actor

        - `api_key_id: string`

        - `ip_address: string`

        - `user_agent: string`

      - `UserActor object`

        - `type: optional "user_actor"`

          default: user_actor

        - `email_address: string`

          format: email

        - `ip_address: string`

        - `user_agent: string`

        - `user_id: string`

      - `UnauthenticatedUserActor object`

        - `type: optional "unauthenticated_user_actor"`

          default: unauthenticated_user_actor

        - `ip_address: string`

        - `user_agent: string`

        - `unauthenticated_email_address: optional string or null`

          format: email

      - `AnthropicActor object`

        - `type: optional "anthropic_actor"`

          default: anthropic_actor

        - `email_address: optional string or null`

          format: email

      - `SystemActor object`

        Automated background processing performed by Anthropic systems, acting
        without a user or customer credential.

        - `type: optional "system_actor"`

          default: system_actor

        - `service: optional string or null`

          Name of the automated process that performed the action, when known.

      - `AgentActor object`

        An agent acting under its own identity rather than a user's.

        - `type: optional "agent_actor"`

          default: agent_actor

        - `agent_id: string`

          The agent's ID, such as "cagt_01HX...".

      - `AdminAPIKeyActor object`

        - `type: optional "admin_api_key_actor"`

          default: admin_api_key_actor

        - `admin_api_key_id: string`

        - `ip_address: string`

        - `user_agent: string`

      - `ServiceAccountActor object`

        - `type: optional "service_account_actor"`

          default: service_account_actor

        - `ip_address: string`

        - `service_account_id: string`

        - `user_agent: string`

      - `ScimDirectorySyncActor object`

        - `type: optional "scim_directory_sync_actor"`

          default: scim_directory_sync_actor

        - `directory_id: string`

        - `workos_event_id: string`

        - `idp_connection_type: optional string or null`

      - `FederatedIdentityActor object`

        A federated external workload authenticated via a verified OIDC token.

        Carries the verified issuer, subject, and audience claims from the
        presented JWT.

        - `type: optional "federated_identity_actor"`

          default: federated_identity_actor

        - `issuer: string`

        - `subject: string`

        - `audience: optional array of string`

        - `ip_address: optional string or null`

        - `user_agent: optional string or null`

      - `FederatedActor object`

        An external identity asserted by a trusted provider — a cloud-provider
        gateway or a customer-registered federation issuer — acting without an
        Anthropic-provisioned account or service account.

        - `type: optional "federated_actor"`

          default: federated_actor

        - `provider: Aws or Azure or Gcp or Oidc`

          - `Aws object`

            Asserting party: the AWS account the organization is bound to.

            - `type: optional "aws"`

              default: aws

            - `account_id: string`

            - `signed_principal: string`

              The AWS-signed ARN of the IAM principal that requested the token.

          - `Azure object`

            Asserting party: the Azure subscription the organization is bound to.

            - `type: optional "azure"`

              default: azure

            - `subscription_id: string`

          - `Gcp object`

            Asserting party: the GCP project the organization is bound to.

            - `type: optional "gcp"`

              default: gcp

            - `project_number: string`

          - `Oidc object`

            Asserting party: a customer-registered OIDC federation issuer.

            - `type: optional "oidc"`

              default: oidc

            - `issuer: optional string or null`

              The federation issuer's URL. Null when the presented credential failed verification.

        - `ip_address: optional string or null`

        - `subject: optional string or null`

          The provider's verified identifier for the caller; its form depends on the provider.

        - `user_agent: optional string or null`

      - `AttestedDeviceActor object`

        An attested mobile device authenticated via Apple App Attest.

        - `type: optional "attested_device_actor"`

          default: attested_device_actor

        - `external_client_id: string`

        - `kid_hash: string`

        - `ip_address: optional string or null`

        - `user_agent: optional string or null`

    - `claude_chat_snapshot_id: string`

    - `id: optional string`

      Unique identifier for the activity e.g. 'activity_abcd1234'

    - `claude_chat_id: optional string or null`

    - `created_at: optional string`

      When this activity occurred.

      format: date-time

    - `organization_id: optional string or null`

      Organization ID this activity is associated with

    - `organization_uuid: optional string or null`

      Organization UUID where the activity occurred. Null when the activity is not tied to an organization (for example, login and logout events or calls to the Compliance API).

  - `ClaudeArtifactConnectorShareCreated object`

    A member turned on Live sharing for one of their connectors on an artifact. The calls they approved run with their access when other people view the artifact, as the organization's sharing settings allow. Results can be saved in the artifact.

    - `type: optional "claude_artifact_connector_share_created"`

      default: claude_artifact_connector_share_created

    - `action: "created" or "replaced" or "unspecified"`

      Whether this share was new (`created`) or took the place of the member's earlier share of this connector on this artifact, with a new set of approved calls (`replaced`). Values may be added over time; treat an unrecognized value as `created`. `unspecified` is never emitted.

      - `"created"`

      - `"replaced"`

      - `"unspecified"`

    - `actor: APIActor or UserActor or UnauthenticatedUserActor or 9 more`

      - `APIActor object`

        - `type: optional "api_actor"`

          default: api_actor

        - `api_key_id: string`

        - `ip_address: string`

        - `user_agent: string`

      - `UserActor object`

        - `type: optional "user_actor"`

          default: user_actor

        - `email_address: string`

          format: email

        - `ip_address: string`

        - `user_agent: string`

        - `user_id: string`

      - `UnauthenticatedUserActor object`

        - `type: optional "unauthenticated_user_actor"`

          default: unauthenticated_user_actor

        - `ip_address: string`

        - `user_agent: string`

        - `unauthenticated_email_address: optional string or null`

          format: email

      - `AnthropicActor object`

        - `type: optional "anthropic_actor"`

          default: anthropic_actor

        - `email_address: optional string or null`

          format: email

      - `SystemActor object`

        Automated background processing performed by Anthropic systems, acting
        without a user or customer credential.

        - `type: optional "system_actor"`

          default: system_actor

        - `service: optional string or null`

          Name of the automated process that performed the action, when known.

      - `AgentActor object`

        An agent acting under its own identity rather than a user's.

        - `type: optional "agent_actor"`

          default: agent_actor

        - `agent_id: string`

          The agent's ID, such as "cagt_01HX...".

      - `AdminAPIKeyActor object`

        - `type: optional "admin_api_key_actor"`

          default: admin_api_key_actor

        - `admin_api_key_id: string`

        - `ip_address: string`

        - `user_agent: string`

      - `ServiceAccountActor object`

        - `type: optional "service_account_actor"`

          default: service_account_actor

        - `ip_address: string`

        - `service_account_id: string`

        - `user_agent: string`

      - `ScimDirectorySyncActor object`

        - `type: optional "scim_directory_sync_actor"`

          default: scim_directory_sync_actor

        - `directory_id: string`

        - `workos_event_id: string`

        - `idp_connection_type: optional string or null`

      - `FederatedIdentityActor object`

        A federated external workload authenticated via a verified OIDC token.

        Carries the verified issuer, subject, and audience claims from the
        presented JWT.

        - `type: optional "federated_identity_actor"`

          default: federated_identity_actor

        - `issuer: string`

        - `subject: string`

        - `audience: optional array of string`

        - `ip_address: optional string or null`

        - `user_agent: optional string or null`

      - `FederatedActor object`

        An external identity asserted by a trusted provider — a cloud-provider
        gateway or a customer-registered federation issuer — acting without an
        Anthropic-provisioned account or service account.

        - `type: optional "federated_actor"`

          default: federated_actor

        - `provider: Aws or Azure or Gcp or Oidc`

          - `Aws object`

            Asserting party: the AWS account the organization is bound to.

            - `type: optional "aws"`

              default: aws

            - `account_id: string`

            - `signed_principal: string`

              The AWS-signed ARN of the IAM principal that requested the token.

          - `Azure object`

            Asserting party: the Azure subscription the organization is bound to.

            - `type: optional "azure"`

              default: azure

            - `subscription_id: string`

          - `Gcp object`

            Asserting party: the GCP project the organization is bound to.

            - `type: optional "gcp"`

              default: gcp

            - `project_number: string`

          - `Oidc object`

            Asserting party: a customer-registered OIDC federation issuer.

            - `type: optional "oidc"`

              default: oidc

            - `issuer: optional string or null`

              The federation issuer's URL. Null when the presented credential failed verification.

        - `ip_address: optional string or null`

        - `subject: optional string or null`

          The provider's verified identifier for the caller; its form depends on the provider.

        - `user_agent: optional string or null`

      - `AttestedDeviceActor object`

        An attested mobile device authenticated via Apple App Attest.

        - `type: optional "attested_device_actor"`

          default: attested_device_actor

        - `external_client_id: string`

        - `kid_hash: string`

        - `ip_address: optional string or null`

        - `user_agent: optional string or null`

    - `approved_call_count: number`

      The number of distinct connector calls the member approved in this share; the calls themselves are not part of this record.

    - `claude_artifact_id: string`

      Tagged ID of the artifact the connector was shared on.

    - `mcp_server_id: string`

      Tagged ID of the member's connector (MCP server) that was shared.

    - `id: optional string`

      Unique identifier for the activity e.g. 'activity_abcd1234'

    - `created_at: optional string`

      When this activity occurred.

      format: date-time

    - `organization_id: optional string or null`

      Organization ID this activity is associated with

    - `organization_uuid: optional string or null`

      Organization UUID where the activity occurred. Null when the activity is not tied to an organization (for example, login and logout events or calls to the Compliance API).

  - `ClaudeArtifactConnectorShareRevoked object`

    A member's share of a connector (MCP server) on an artifact was revoked, so the artifact no longer runs that connector's calls with the member's access; the actor is whoever revoked it, or the system when the sharing member was found to have view access only. A share can also stop working, for a time or for good, with no such record: for example when the artifact is deleted (see claude_published_artifact_deleted), when the member removes the connector or their account is removed, when the sharing member has not opened the artifact for a long time, when the sharing member no longer has direct access to the artifact, or when an administrator turns Live sharing off.

    - `type: optional "claude_artifact_connector_share_revoked"`

      default: claude_artifact_connector_share_revoked

    - `actor: APIActor or UserActor or UnauthenticatedUserActor or 9 more`

      - `APIActor object`

        - `type: optional "api_actor"`

          default: api_actor

        - `api_key_id: string`

        - `ip_address: string`

        - `user_agent: string`

      - `UserActor object`

        - `type: optional "user_actor"`

          default: user_actor

        - `email_address: string`

          format: email

        - `ip_address: string`

        - `user_agent: string`

        - `user_id: string`

      - `UnauthenticatedUserActor object`

        - `type: optional "unauthenticated_user_actor"`

          default: unauthenticated_user_actor

        - `ip_address: string`

        - `user_agent: string`

        - `unauthenticated_email_address: optional string or null`

          format: email

      - `AnthropicActor object`

        - `type: optional "anthropic_actor"`

          default: anthropic_actor

        - `email_address: optional string or null`

          format: email

      - `SystemActor object`

        Automated background processing performed by Anthropic systems, acting
        without a user or customer credential.

        - `type: optional "system_actor"`

          default: system_actor

        - `service: optional string or null`

          Name of the automated process that performed the action, when known.

      - `AgentActor object`

        An agent acting under its own identity rather than a user's.

        - `type: optional "agent_actor"`

          default: agent_actor

        - `agent_id: string`

          The agent's ID, such as "cagt_01HX...".

      - `AdminAPIKeyActor object`

        - `type: optional "admin_api_key_actor"`

          default: admin_api_key_actor

        - `admin_api_key_id: string`

        - `ip_address: string`

        - `user_agent: string`

      - `ServiceAccountActor object`

        - `type: optional "service_account_actor"`

          default: service_account_actor

        - `ip_address: string`

        - `service_account_id: string`

        - `user_agent: string`

      - `ScimDirectorySyncActor object`

        - `type: optional "scim_directory_sync_actor"`

          default: scim_directory_sync_actor

        - `directory_id: string`

        - `workos_event_id: string`

        - `idp_connection_type: optional string or null`

      - `FederatedIdentityActor object`

        A federated external workload authenticated via a verified OIDC token.

        Carries the verified issuer, subject, and audience claims from the
        presented JWT.

        - `type: optional "federated_identity_actor"`

          default: federated_identity_actor

        - `issuer: string`

        - `subject: string`

        - `audience: optional array of string`

        - `ip_address: optional string or null`

        - `user_agent: optional string or null`

      - `FederatedActor object`

        An external identity asserted by a trusted provider — a cloud-provider
        gateway or a customer-registered federation issuer — acting without an
        Anthropic-provisioned account or service account.

        - `type: optional "federated_actor"`

          default: federated_actor

        - `provider: Aws or Azure or Gcp or Oidc`

          - `Aws object`

            Asserting party: the AWS account the organization is bound to.

            - `type: optional "aws"`

              default: aws

            - `account_id: string`

            - `signed_principal: string`

              The AWS-signed ARN of the IAM principal that requested the token.

          - `Azure object`

            Asserting party: the Azure subscription the organization is bound to.

            - `type: optional "azure"`

              default: azure

            - `subscription_id: string`

          - `Gcp object`

            Asserting party: the GCP project the organization is bound to.

            - `type: optional "gcp"`

              default: gcp

            - `project_number: string`

          - `Oidc object`

            Asserting party: a customer-registered OIDC federation issuer.

            - `type: optional "oidc"`

              default: oidc

            - `issuer: optional string or null`

              The federation issuer's URL. Null when the presented credential failed verification.

        - `ip_address: optional string or null`

        - `subject: optional string or null`

          The provider's verified identifier for the caller; its form depends on the provider.

        - `user_agent: optional string or null`

      - `AttestedDeviceActor object`

        An attested mobile device authenticated via Apple App Attest.

        - `type: optional "attested_device_actor"`

          default: attested_device_actor

        - `external_client_id: string`

        - `kid_hash: string`

        - `ip_address: optional string or null`

        - `user_agent: optional string or null`

    - `claude_artifact_id: string`

      Tagged ID of the artifact the connector had been shared on.

    - `mcp_server_id: string`

      Tagged ID of the connector (MCP server) whose share was revoked.

    - `reason: "replaced" or "sharer_lost_edit_access" or "unspecified" or "withdrawn"`

      Why the share was revoked: `withdrawn` (someone who could edit the artifact, or the sharing member, withdrew it), `replaced` (a newer share of a connector of the same name on this artifact took its place, from another member or from the same member after connecting the connector again) or `sharer_lost_edit_access` (the sharing member could still view the artifact but no longer edit it; recorded when the artifact is next opened, which can be later than the change). Values may be added over time; treat an unrecognized value as `withdrawn`. `unspecified` is never emitted.

      - `"replaced"`

      - `"sharer_lost_edit_access"`

      - `"unspecified"`

      - `"withdrawn"`

    - `shared_by_user_id: string`

      Tagged ID of the member whose share it was; the actor is who or what revoked it.

    - `id: optional string`

      Unique identifier for the activity e.g. 'activity_abcd1234'

    - `created_at: optional string`

      When this activity occurred.

      format: date-time

    - `organization_id: optional string or null`

      Organization ID this activity is associated with

    - `organization_uuid: optional string or null`

      Organization UUID where the activity occurred. Null when the activity is not tied to an organization (for example, login and logout events or calls to the Compliance API).

  - `ClaudeArtifactDuplicated object`

    A user duplicated an artifact they could view into a new artifact that they own. The actor is the user who created the copy; the source artifact is not modified.

    - `type: optional "claude_artifact_duplicated"`

      default: claude_artifact_duplicated

    - `actor: APIActor or UserActor or UnauthenticatedUserActor or 9 more`

      - `APIActor object`

        - `type: optional "api_actor"`

          default: api_actor

        - `api_key_id: string`

        - `ip_address: string`

        - `user_agent: string`

      - `UserActor object`

        - `type: optional "user_actor"`

          default: user_actor

        - `email_address: string`

          format: email

        - `ip_address: string`

        - `user_agent: string`

        - `user_id: string`

      - `UnauthenticatedUserActor object`

        - `type: optional "unauthenticated_user_actor"`

          default: unauthenticated_user_actor

        - `ip_address: string`

        - `user_agent: string`

        - `unauthenticated_email_address: optional string or null`

          format: email

      - `AnthropicActor object`

        - `type: optional "anthropic_actor"`

          default: anthropic_actor

        - `email_address: optional string or null`

          format: email

      - `SystemActor object`

        Automated background processing performed by Anthropic systems, acting
        without a user or customer credential.

        - `type: optional "system_actor"`

          default: system_actor

        - `service: optional string or null`

          Name of the automated process that performed the action, when known.

      - `AgentActor object`

        An agent acting under its own identity rather than a user's.

        - `type: optional "agent_actor"`

          default: agent_actor

        - `agent_id: string`

          The agent's ID, such as "cagt_01HX...".

      - `AdminAPIKeyActor object`

        - `type: optional "admin_api_key_actor"`

          default: admin_api_key_actor

        - `admin_api_key_id: string`

        - `ip_address: string`

        - `user_agent: string`

      - `ServiceAccountActor object`

        - `type: optional "service_account_actor"`

          default: service_account_actor

        - `ip_address: string`

        - `service_account_id: string`

        - `user_agent: string`

      - `ScimDirectorySyncActor object`

        - `type: optional "scim_directory_sync_actor"`

          default: scim_directory_sync_actor

        - `directory_id: string`

        - `workos_event_id: string`

        - `idp_connection_type: optional string or null`

      - `FederatedIdentityActor object`

        A federated external workload authenticated via a verified OIDC token.

        Carries the verified issuer, subject, and audience claims from the
        presented JWT.

        - `type: optional "federated_identity_actor"`

          default: federated_identity_actor

        - `issuer: string`

        - `subject: string`

        - `audience: optional array of string`

        - `ip_address: optional string or null`

        - `user_agent: optional string or null`

      - `FederatedActor object`

        An external identity asserted by a trusted provider — a cloud-provider
        gateway or a customer-registered federation issuer — acting without an
        Anthropic-provisioned account or service account.

        - `type: optional "federated_actor"`

          default: federated_actor

        - `provider: Aws or Azure or Gcp or Oidc`

          - `Aws object`

            Asserting party: the AWS account the organization is bound to.

            - `type: optional "aws"`

              default: aws

            - `account_id: string`

            - `signed_principal: string`

              The AWS-signed ARN of the IAM principal that requested the token.

          - `Azure object`

            Asserting party: the Azure subscription the organization is bound to.

            - `type: optional "azure"`

              default: azure

            - `subscription_id: string`

          - `Gcp object`

            Asserting party: the GCP project the organization is bound to.

            - `type: optional "gcp"`

              default: gcp

            - `project_number: string`

          - `Oidc object`

            Asserting party: a customer-registered OIDC federation issuer.

            - `type: optional "oidc"`

              default: oidc

            - `issuer: optional string or null`

              The federation issuer's URL. Null when the presented credential failed verification.

        - `ip_address: optional string or null`

        - `subject: optional string or null`

          The provider's verified identifier for the caller; its form depends on the provider.

        - `user_agent: optional string or null`

      - `AttestedDeviceActor object`

        An attested mobile device authenticated via Apple App Attest.

        - `type: optional "attested_device_actor"`

          default: attested_device_actor

        - `external_client_id: string`

        - `kid_hash: string`

        - `ip_address: optional string or null`

        - `user_agent: optional string or null`

    - `claude_artifact_id: string`

      Tagged ID of the new artifact created by the duplication. It is owned by the actor and is independent of the source artifact.

    - `source_claude_artifact_id: string`

      Tagged ID of the artifact that was copied.

    - `id: optional string`

      Unique identifier for the activity e.g. 'activity_abcd1234'

    - `created_at: optional string`

      When this activity occurred.

      format: date-time

    - `organization_id: optional string or null`

      Organization ID this activity is associated with

    - `organization_uuid: optional string or null`

      Organization UUID where the activity occurred. Null when the activity is not tied to an organization (for example, login and logout events or calls to the Compliance API).

    - `source_claude_artifact_version_id: optional string or null`

      The version of the source artifact that was copied into the new artifact.

  - `ClaudeArtifactExported object`

    A person exported a Claude Docs document from its page on claude.ai, saved a file from an artifact's page, or sent a Claude Docs, Sheets or Slides file to Google Drive, or Claude or an artifact's code exported a document through the Claude Docs connector; one export can record more than one activity, and some exports by an artifact's code are not recorded.

    - `type: optional "claude_artifact_exported"`

      default: claude_artifact_exported

    - `actor: APIActor or UserActor or UnauthenticatedUserActor or 9 more`

      - `APIActor object`

        - `type: optional "api_actor"`

          default: api_actor

        - `api_key_id: string`

        - `ip_address: string`

        - `user_agent: string`

      - `UserActor object`

        - `type: optional "user_actor"`

          default: user_actor

        - `email_address: string`

          format: email

        - `ip_address: string`

        - `user_agent: string`

        - `user_id: string`

      - `UnauthenticatedUserActor object`

        - `type: optional "unauthenticated_user_actor"`

          default: unauthenticated_user_actor

        - `ip_address: string`

        - `user_agent: string`

        - `unauthenticated_email_address: optional string or null`

          format: email

      - `AnthropicActor object`

        - `type: optional "anthropic_actor"`

          default: anthropic_actor

        - `email_address: optional string or null`

          format: email

      - `SystemActor object`

        Automated background processing performed by Anthropic systems, acting
        without a user or customer credential.

        - `type: optional "system_actor"`

          default: system_actor

        - `service: optional string or null`

          Name of the automated process that performed the action, when known.

      - `AgentActor object`

        An agent acting under its own identity rather than a user's.

        - `type: optional "agent_actor"`

          default: agent_actor

        - `agent_id: string`

          The agent's ID, such as "cagt_01HX...".

      - `AdminAPIKeyActor object`

        - `type: optional "admin_api_key_actor"`

          default: admin_api_key_actor

        - `admin_api_key_id: string`

        - `ip_address: string`

        - `user_agent: string`

      - `ServiceAccountActor object`

        - `type: optional "service_account_actor"`

          default: service_account_actor

        - `ip_address: string`

        - `service_account_id: string`

        - `user_agent: string`

      - `ScimDirectorySyncActor object`

        - `type: optional "scim_directory_sync_actor"`

          default: scim_directory_sync_actor

        - `directory_id: string`

        - `workos_event_id: string`

        - `idp_connection_type: optional string or null`

      - `FederatedIdentityActor object`

        A federated external workload authenticated via a verified OIDC token.

        Carries the verified issuer, subject, and audience claims from the
        presented JWT.

        - `type: optional "federated_identity_actor"`

          default: federated_identity_actor

        - `issuer: string`

        - `subject: string`

        - `audience: optional array of string`

        - `ip_address: optional string or null`

        - `user_agent: optional string or null`

      - `FederatedActor object`

        An external identity asserted by a trusted provider — a cloud-provider
        gateway or a customer-registered federation issuer — acting without an
        Anthropic-provisioned account or service account.

        - `type: optional "federated_actor"`

          default: federated_actor

        - `provider: Aws or Azure or Gcp or Oidc`

          - `Aws object`

            Asserting party: the AWS account the organization is bound to.

            - `type: optional "aws"`

              default: aws

            - `account_id: string`

            - `signed_principal: string`

              The AWS-signed ARN of the IAM principal that requested the token.

          - `Azure object`

            Asserting party: the Azure subscription the organization is bound to.

            - `type: optional "azure"`

              default: azure

            - `subscription_id: string`

          - `Gcp object`

            Asserting party: the GCP project the organization is bound to.

            - `type: optional "gcp"`

              default: gcp

            - `project_number: string`

          - `Oidc object`

            Asserting party: a customer-registered OIDC federation issuer.

            - `type: optional "oidc"`

              default: oidc

            - `issuer: optional string or null`

              The federation issuer's URL. Null when the presented credential failed verification.

        - `ip_address: optional string or null`

        - `subject: optional string or null`

          The provider's verified identifier for the caller; its form depends on the provider.

        - `user_agent: optional string or null`

      - `AttestedDeviceActor object`

        An attested mobile device authenticated via Apple App Attest.

        - `type: optional "attested_device_actor"`

          default: attested_device_actor

        - `external_client_id: string`

        - `kid_hash: string`

        - `ip_address: optional string or null`

        - `user_agent: optional string or null`

    - `claude_artifact_id: string`

      Tagged ID of the artifact. The title, the file name and the contents are not recorded.

    - `export_format: "csv" or "docx" or "html" or 9 more`

      The format of the export. "unspecified" is any other format. Values may be added over time.

      - `"csv"`

      - `"docx"`

      - `"html"`

      - `"image"`

      - `"markdown"`

      - `"pdf"`

      - `"pptx"`

      - `"text"`

      - `"unspecified"`

      - `"video"`

      - `"xlsx"`

      - `"zip"`

    - `id: optional string`

      Unique identifier for the activity e.g. 'activity_abcd1234'

    - `acted_through: optional "claude_tool" or "unspecified" or null`

      The value is `claude_tool` if Claude made the export. In that case, `actor` identifies the person Claude acted for or the agent Claude acted as. The value is null if the export came from an artifact's page or code. This field is always present. Values may be added over time.

      - `"claude_tool"`

      - `"unspecified"`

    - `actor_outside_organization: optional boolean or null`

      True when the person, such as someone invited to the artifact by email, belongs to a different organization than the artifact owner's organization, where this activity is recorded. Always present.

    - `created_at: optional string`

      When this activity occurred.

      format: date-time

    - `export_destination: optional "device" or "google_drive" or "notion" or "unspecified" or null`

      Where the export went. "unspecified" is a Claude Docs document that was served as a file or as Markdown to copy, which may never have been saved. Always present. Values may be added over time.

      - `"device"`

      - `"google_drive"`

      - `"notion"`

      - `"unspecified"`

    - `organization_id: optional string or null`

      Organization ID this activity is associated with

    - `organization_uuid: optional string or null`

      Organization UUID where the activity occurred. Null when the activity is not tied to an organization (for example, login and logout events or calls to the Compliance API).

    - `size_bytes: optional number or null`

      The size of the exported file in bytes, or null when it is not known.

  - `ClaudeArtifactExternalSharingPermissionUpdated object`

    An organization admin allowed one artifact to be shared outside the organization by link while the organization-wide external sharing setting was off, or revoked that permission.

    - `type: optional "claude_artifact_external_sharing_permission_updated"`

      default: claude_artifact_external_sharing_permission_updated

    - `action: "allowed" or "revoked" or "unspecified"`

      Whether the permission was allowed or revoked.

      - `"allowed"`

      - `"revoked"`

      - `"unspecified"`

    - `actor: APIActor or UserActor or UnauthenticatedUserActor or 9 more`

      - `APIActor object`

        - `type: optional "api_actor"`

          default: api_actor

        - `api_key_id: string`

        - `ip_address: string`

        - `user_agent: string`

      - `UserActor object`

        - `type: optional "user_actor"`

          default: user_actor

        - `email_address: string`

          format: email

        - `ip_address: string`

        - `user_agent: string`

        - `user_id: string`

      - `UnauthenticatedUserActor object`

        - `type: optional "unauthenticated_user_actor"`

          default: unauthenticated_user_actor

        - `ip_address: string`

        - `user_agent: string`

        - `unauthenticated_email_address: optional string or null`

          format: email

      - `AnthropicActor object`

        - `type: optional "anthropic_actor"`

          default: anthropic_actor

        - `email_address: optional string or null`

          format: email

      - `SystemActor object`

        Automated background processing performed by Anthropic systems, acting
        without a user or customer credential.

        - `type: optional "system_actor"`

          default: system_actor

        - `service: optional string or null`

          Name of the automated process that performed the action, when known.

      - `AgentActor object`

        An agent acting under its own identity rather than a user's.

        - `type: optional "agent_actor"`

          default: agent_actor

        - `agent_id: string`

          The agent's ID, such as "cagt_01HX...".

      - `AdminAPIKeyActor object`

        - `type: optional "admin_api_key_actor"`

          default: admin_api_key_actor

        - `admin_api_key_id: string`

        - `ip_address: string`

        - `user_agent: string`

      - `ServiceAccountActor object`

        - `type: optional "service_account_actor"`

          default: service_account_actor

        - `ip_address: string`

        - `service_account_id: string`

        - `user_agent: string`

      - `ScimDirectorySyncActor object`

        - `type: optional "scim_directory_sync_actor"`

          default: scim_directory_sync_actor

        - `directory_id: string`

        - `workos_event_id: string`

        - `idp_connection_type: optional string or null`

      - `FederatedIdentityActor object`

        A federated external workload authenticated via a verified OIDC token.

        Carries the verified issuer, subject, and audience claims from the
        presented JWT.

        - `type: optional "federated_identity_actor"`

          default: federated_identity_actor

        - `issuer: string`

        - `subject: string`

        - `audience: optional array of string`

        - `ip_address: optional string or null`

        - `user_agent: optional string or null`

      - `FederatedActor object`

        An external identity asserted by a trusted provider — a cloud-provider
        gateway or a customer-registered federation issuer — acting without an
        Anthropic-provisioned account or service account.

        - `type: optional "federated_actor"`

          default: federated_actor

        - `provider: Aws or Azure or Gcp or Oidc`

          - `Aws object`

            Asserting party: the AWS account the organization is bound to.

            - `type: optional "aws"`

              default: aws

            - `account_id: string`

            - `signed_principal: string`

              The AWS-signed ARN of the IAM principal that requested the token.

          - `Azure object`

            Asserting party: the Azure subscription the organization is bound to.

            - `type: optional "azure"`

              default: azure

            - `subscription_id: string`

          - `Gcp object`

            Asserting party: the GCP project the organization is bound to.

            - `type: optional "gcp"`

              default: gcp

            - `project_number: string`

          - `Oidc object`

            Asserting party: a customer-registered OIDC federation issuer.

            - `type: optional "oidc"`

              default: oidc

            - `issuer: optional string or null`

              The federation issuer's URL. Null when the presented credential failed verification.

        - `ip_address: optional string or null`

        - `subject: optional string or null`

          The provider's verified identifier for the caller; its form depends on the provider.

        - `user_agent: optional string or null`

      - `AttestedDeviceActor object`

        An attested mobile device authenticated via Apple App Attest.

        - `type: optional "attested_device_actor"`

          default: attested_device_actor

        - `external_client_id: string`

        - `kid_hash: string`

        - `ip_address: optional string or null`

        - `user_agent: optional string or null`

    - `claude_artifact_id: string`

      Tagged ID of the artifact.

    - `id: optional string`

      Unique identifier for the activity e.g. 'activity_abcd1234'

    - `created_at: optional string`

      When this activity occurred.

      format: date-time

    - `organization_id: optional string or null`

      Organization ID this activity is associated with

    - `organization_uuid: optional string or null`

      Organization UUID where the activity occurred. Null when the activity is not tied to an organization (for example, login and logout events or calls to the Compliance API).

  - `ClaudeArtifactFolderCreated object`

    A folder for artifacts was created, inside another folder or in none.

    - `type: optional "claude_artifact_folder_created"`

      default: claude_artifact_folder_created

    - `actor: APIActor or UserActor or UnauthenticatedUserActor or 9 more`

      - `APIActor object`

        - `type: optional "api_actor"`

          default: api_actor

        - `api_key_id: string`

        - `ip_address: string`

        - `user_agent: string`

      - `UserActor object`

        - `type: optional "user_actor"`

          default: user_actor

        - `email_address: string`

          format: email

        - `ip_address: string`

        - `user_agent: string`

        - `user_id: string`

      - `UnauthenticatedUserActor object`

        - `type: optional "unauthenticated_user_actor"`

          default: unauthenticated_user_actor

        - `ip_address: string`

        - `user_agent: string`

        - `unauthenticated_email_address: optional string or null`

          format: email

      - `AnthropicActor object`

        - `type: optional "anthropic_actor"`

          default: anthropic_actor

        - `email_address: optional string or null`

          format: email

      - `SystemActor object`

        Automated background processing performed by Anthropic systems, acting
        without a user or customer credential.

        - `type: optional "system_actor"`

          default: system_actor

        - `service: optional string or null`

          Name of the automated process that performed the action, when known.

      - `AgentActor object`

        An agent acting under its own identity rather than a user's.

        - `type: optional "agent_actor"`

          default: agent_actor

        - `agent_id: string`

          The agent's ID, such as "cagt_01HX...".

      - `AdminAPIKeyActor object`

        - `type: optional "admin_api_key_actor"`

          default: admin_api_key_actor

        - `admin_api_key_id: string`

        - `ip_address: string`

        - `user_agent: string`

      - `ServiceAccountActor object`

        - `type: optional "service_account_actor"`

          default: service_account_actor

        - `ip_address: string`

        - `service_account_id: string`

        - `user_agent: string`

      - `ScimDirectorySyncActor object`

        - `type: optional "scim_directory_sync_actor"`

          default: scim_directory_sync_actor

        - `directory_id: string`

        - `workos_event_id: string`

        - `idp_connection_type: optional string or null`

      - `FederatedIdentityActor object`

        A federated external workload authenticated via a verified OIDC token.

        Carries the verified issuer, subject, and audience claims from the
        presented JWT.

        - `type: optional "federated_identity_actor"`

          default: federated_identity_actor

        - `issuer: string`

        - `subject: string`

        - `audience: optional array of string`

        - `ip_address: optional string or null`

        - `user_agent: optional string or null`

      - `FederatedActor object`

        An external identity asserted by a trusted provider — a cloud-provider
        gateway or a customer-registered federation issuer — acting without an
        Anthropic-provisioned account or service account.

        - `type: optional "federated_actor"`

          default: federated_actor

        - `provider: Aws or Azure or Gcp or Oidc`

          - `Aws object`

            Asserting party: the AWS account the organization is bound to.

            - `type: optional "aws"`

              default: aws

            - `account_id: string`

            - `signed_principal: string`

              The AWS-signed ARN of the IAM principal that requested the token.

          - `Azure object`

            Asserting party: the Azure subscription the organization is bound to.

            - `type: optional "azure"`

              default: azure

            - `subscription_id: string`

          - `Gcp object`

            Asserting party: the GCP project the organization is bound to.

            - `type: optional "gcp"`

              default: gcp

            - `project_number: string`

          - `Oidc object`

            Asserting party: a customer-registered OIDC federation issuer.

            - `type: optional "oidc"`

              default: oidc

            - `issuer: optional string or null`

              The federation issuer's URL. Null when the presented credential failed verification.

        - `ip_address: optional string or null`

        - `subject: optional string or null`

          The provider's verified identifier for the caller; its form depends on the provider.

        - `user_agent: optional string or null`

      - `AttestedDeviceActor object`

        An attested mobile device authenticated via Apple App Attest.

        - `type: optional "attested_device_actor"`

          default: attested_device_actor

        - `external_client_id: string`

        - `kid_hash: string`

        - `ip_address: optional string or null`

        - `user_agent: optional string or null`

    - `claude_artifact_folder_id: string`

      Tagged ID ("cfld_...") of the folder that was created.

    - `id: optional string`

      Unique identifier for the activity e.g. 'activity_abcd1234'

    - `created_at: optional string`

      When this activity occurred.

      format: date-time

    - `organization_id: optional string or null`

      Organization ID this activity is associated with

    - `organization_uuid: optional string or null`

      Organization UUID where the activity occurred. Null when the activity is not tied to an organization (for example, login and logout events or calls to the Compliance API).

    - `parent_claude_artifact_folder_id: optional string or null`

      Tagged ID ("cfld_...") of the folder that the new folder was created directly inside; absent when it was created in no other folder.

  - `ClaudeArtifactFolderMoved object`

    A folder for artifacts was moved into, out of or between other folders, by its owner or by someone else, whether or not a folder is shared; the artifacts and folders inside it moved with it and were not recorded as moves of their own.

    - `type: optional "claude_artifact_folder_moved"`

      default: claude_artifact_folder_moved

    - `actor: APIActor or UserActor or UnauthenticatedUserActor or 9 more`

      - `APIActor object`

        - `type: optional "api_actor"`

          default: api_actor

        - `api_key_id: string`

        - `ip_address: string`

        - `user_agent: string`

      - `UserActor object`

        - `type: optional "user_actor"`

          default: user_actor

        - `email_address: string`

          format: email

        - `ip_address: string`

        - `user_agent: string`

        - `user_id: string`

      - `UnauthenticatedUserActor object`

        - `type: optional "unauthenticated_user_actor"`

          default: unauthenticated_user_actor

        - `ip_address: string`

        - `user_agent: string`

        - `unauthenticated_email_address: optional string or null`

          format: email

      - `AnthropicActor object`

        - `type: optional "anthropic_actor"`

          default: anthropic_actor

        - `email_address: optional string or null`

          format: email

      - `SystemActor object`

        Automated background processing performed by Anthropic systems, acting
        without a user or customer credential.

        - `type: optional "system_actor"`

          default: system_actor

        - `service: optional string or null`

          Name of the automated process that performed the action, when known.

      - `AgentActor object`

        An agent acting under its own identity rather than a user's.

        - `type: optional "agent_actor"`

          default: agent_actor

        - `agent_id: string`

          The agent's ID, such as "cagt_01HX...".

      - `AdminAPIKeyActor object`

        - `type: optional "admin_api_key_actor"`

          default: admin_api_key_actor

        - `admin_api_key_id: string`

        - `ip_address: string`

        - `user_agent: string`

      - `ServiceAccountActor object`

        - `type: optional "service_account_actor"`

          default: service_account_actor

        - `ip_address: string`

        - `service_account_id: string`

        - `user_agent: string`

      - `ScimDirectorySyncActor object`

        - `type: optional "scim_directory_sync_actor"`

          default: scim_directory_sync_actor

        - `directory_id: string`

        - `workos_event_id: string`

        - `idp_connection_type: optional string or null`

      - `FederatedIdentityActor object`

        A federated external workload authenticated via a verified OIDC token.

        Carries the verified issuer, subject, and audience claims from the
        presented JWT.

        - `type: optional "federated_identity_actor"`

          default: federated_identity_actor

        - `issuer: string`

        - `subject: string`

        - `audience: optional array of string`

        - `ip_address: optional string or null`

        - `user_agent: optional string or null`

      - `FederatedActor object`

        An external identity asserted by a trusted provider — a cloud-provider
        gateway or a customer-registered federation issuer — acting without an
        Anthropic-provisioned account or service account.

        - `type: optional "federated_actor"`

          default: federated_actor

        - `provider: Aws or Azure or Gcp or Oidc`

          - `Aws object`

            Asserting party: the AWS account the organization is bound to.

            - `type: optional "aws"`

              default: aws

            - `account_id: string`

            - `signed_principal: string`

              The AWS-signed ARN of the IAM principal that requested the token.

          - `Azure object`

            Asserting party: the Azure subscription the organization is bound to.

            - `type: optional "azure"`

              default: azure

            - `subscription_id: string`

          - `Gcp object`

            Asserting party: the GCP project the organization is bound to.

            - `type: optional "gcp"`

              default: gcp

            - `project_number: string`

          - `Oidc object`

            Asserting party: a customer-registered OIDC federation issuer.

            - `type: optional "oidc"`

              default: oidc

            - `issuer: optional string or null`

              The federation issuer's URL. Null when the presented credential failed verification.

        - `ip_address: optional string or null`

        - `subject: optional string or null`

          The provider's verified identifier for the caller; its form depends on the provider.

        - `user_agent: optional string or null`

      - `AttestedDeviceActor object`

        An attested mobile device authenticated via Apple App Attest.

        - `type: optional "attested_device_actor"`

          default: attested_device_actor

        - `external_client_id: string`

        - `kid_hash: string`

        - `ip_address: optional string or null`

        - `user_agent: optional string or null`

    - `claude_artifact_folder_id: string`

      Tagged ID ("cfld_...") of the folder that was moved.

    - `id: optional string`

      Unique identifier for the activity e.g. 'activity_abcd1234'

    - `created_at: optional string`

      When this activity occurred.

      format: date-time

    - `member_gained_count: optional number or null`

      The number of people with whom a folder containing the moved folder, directly or through other folders, was individually shared after the move and none was before; people who gained access only another way, such as through a group or organization-wide sharing, are not counted, so zero does not mean that nobody gained access, and those counted can already have had access another way, for example through the moved folder's own sharing; absent when it could not be determined.

    - `member_lost_count: optional number or null`

      The number of people with whom a folder containing the moved folder, directly or through other folders, was individually shared before the move and none was after; people who had access only another way, such as through a group or organization-wide sharing, are not counted, so zero does not mean that nobody lost access, and those counted can still have access another way, for example through the moved folder's own sharing; absent when it could not be determined.

    - `member_lowered_count: optional number or null`

      The number of people with whom a folder containing the moved folder, directly or through other folders, was individually shared both before and after the move, at a lower access level after than before; a person's level is the highest that any of those folders gave them, and the moved folder's own sharing is not compared; absent when it could not be determined.

    - `member_raised_count: optional number or null`

      The number of people with whom a folder containing the moved folder, directly or through other folders, was individually shared both before and after the move, at a higher access level after than before; a person's level is the highest that any of those folders gave them, and the moved folder's own sharing is not compared; absent when it could not be determined.

    - `moved_by_owner: optional boolean or null`

      True when the person who moved the folder was its owner, false when it was someone else.

    - `organization_id: optional string or null`

      Organization ID this activity is associated with

    - `organization_sharing_change: optional "gained" or "lost" or "lowered" or 3 more or null`

      How the move changed the sharing with the whole organization of the folders containing the moved folder, directly or through other folders, by the highest access level that any of them gave the whole organization before and after the move: `gained` when none gave any before and one did after, `lost` when one did before and none did after, `raised` or `lowered` when that level was higher or lower after the move, `unchanged` when it was the same or none gave any; this follows the sharing saved on those folders, which can differ from who can open them, for example while sharing with the whole organization is turned off; the moved folder's own sharing is not compared; absent when it could not be determined.

      - `"gained"`

      - `"lost"`

      - `"lowered"`

      - `"raised"`

      - `"unchanged"`

      - `"unspecified"`

    - `organization_uuid: optional string or null`

      Organization UUID where the activity occurred. Null when the activity is not tied to an organization (for example, login and logout events or calls to the Compliance API).

    - `parent_claude_artifact_folder_id: optional string or null`

      Tagged ID ("cfld_...") of the folder that directly contained the moved folder after the move; absent when the moved folder was left in no other folder.

    - `previous_parent_claude_artifact_folder_id: optional string or null`

      Tagged ID ("cfld_...") of the folder that directly contained the moved folder before the move; absent when the moved folder was in no other folder, or when that could not be determined.

  - `ClaudeArtifactInviteAccepted object`

    Someone outside the organization signed in with a verified account and accepted an invitation to an artifact, and can now open it; recorded in the artifact owner's organization. The person who accepted is identified by `invitee_user_id`.

    - `type: optional "claude_artifact_invite_accepted"`

      default: claude_artifact_invite_accepted

    - `actor: APIActor or UserActor or UnauthenticatedUserActor or 9 more`

      - `APIActor object`

        - `type: optional "api_actor"`

          default: api_actor

        - `api_key_id: string`

        - `ip_address: string`

        - `user_agent: string`

      - `UserActor object`

        - `type: optional "user_actor"`

          default: user_actor

        - `email_address: string`

          format: email

        - `ip_address: string`

        - `user_agent: string`

        - `user_id: string`

      - `UnauthenticatedUserActor object`

        - `type: optional "unauthenticated_user_actor"`

          default: unauthenticated_user_actor

        - `ip_address: string`

        - `user_agent: string`

        - `unauthenticated_email_address: optional string or null`

          format: email

      - `AnthropicActor object`

        - `type: optional "anthropic_actor"`

          default: anthropic_actor

        - `email_address: optional string or null`

          format: email

      - `SystemActor object`

        Automated background processing performed by Anthropic systems, acting
        without a user or customer credential.

        - `type: optional "system_actor"`

          default: system_actor

        - `service: optional string or null`

          Name of the automated process that performed the action, when known.

      - `AgentActor object`

        An agent acting under its own identity rather than a user's.

        - `type: optional "agent_actor"`

          default: agent_actor

        - `agent_id: string`

          The agent's ID, such as "cagt_01HX...".

      - `AdminAPIKeyActor object`

        - `type: optional "admin_api_key_actor"`

          default: admin_api_key_actor

        - `admin_api_key_id: string`

        - `ip_address: string`

        - `user_agent: string`

      - `ServiceAccountActor object`

        - `type: optional "service_account_actor"`

          default: service_account_actor

        - `ip_address: string`

        - `service_account_id: string`

        - `user_agent: string`

      - `ScimDirectorySyncActor object`

        - `type: optional "scim_directory_sync_actor"`

          default: scim_directory_sync_actor

        - `directory_id: string`

        - `workos_event_id: string`

        - `idp_connection_type: optional string or null`

      - `FederatedIdentityActor object`

        A federated external workload authenticated via a verified OIDC token.

        Carries the verified issuer, subject, and audience claims from the
        presented JWT.

        - `type: optional "federated_identity_actor"`

          default: federated_identity_actor

        - `issuer: string`

        - `subject: string`

        - `audience: optional array of string`

        - `ip_address: optional string or null`

        - `user_agent: optional string or null`

      - `FederatedActor object`

        An external identity asserted by a trusted provider — a cloud-provider
        gateway or a customer-registered federation issuer — acting without an
        Anthropic-provisioned account or service account.

        - `type: optional "federated_actor"`

          default: federated_actor

        - `provider: Aws or Azure or Gcp or Oidc`

          - `Aws object`

            Asserting party: the AWS account the organization is bound to.

            - `type: optional "aws"`

              default: aws

            - `account_id: string`

            - `signed_principal: string`

              The AWS-signed ARN of the IAM principal that requested the token.

          - `Azure object`

            Asserting party: the Azure subscription the organization is bound to.

            - `type: optional "azure"`

              default: azure

            - `subscription_id: string`

          - `Gcp object`

            Asserting party: the GCP project the organization is bound to.

            - `type: optional "gcp"`

              default: gcp

            - `project_number: string`

          - `Oidc object`

            Asserting party: a customer-registered OIDC federation issuer.

            - `type: optional "oidc"`

              default: oidc

            - `issuer: optional string or null`

              The federation issuer's URL. Null when the presented credential failed verification.

        - `ip_address: optional string or null`

        - `subject: optional string or null`

          The provider's verified identifier for the caller; its form depends on the provider.

        - `user_agent: optional string or null`

      - `AttestedDeviceActor object`

        An attested mobile device authenticated via Apple App Attest.

        - `type: optional "attested_device_actor"`

          default: attested_device_actor

        - `external_client_id: string`

        - `kid_hash: string`

        - `ip_address: optional string or null`

        - `user_agent: optional string or null`

    - `claude_artifact_id: string`

      Tagged ID of the artifact the invitation is for.

    - `claude_artifact_invite_id: string`

      Tagged ID of the invitation that was accepted.

    - `invitee_email: string`

      Email address the invitation was sent to. If it was accepted with an account that has a different address, this is a placeholder ending in `@accepted-by-link.invalid`, and the created activity with the same invitation ID has the address.

    - `invitee_user_id: string`

      Tagged user ID of the account outside the organization that accepted the invitation.

    - `role: string`

      The access level the invitation grants, for example `reader`.

    - `id: optional string`

      Unique identifier for the activity e.g. 'activity_abcd1234'

    - `created_at: optional string`

      When this activity occurred.

      format: date-time

    - `organization_id: optional string or null`

      Organization ID this activity is associated with

    - `organization_uuid: optional string or null`

      Organization UUID where the activity occurred. Null when the activity is not tied to an organization (for example, login and logout events or calls to the Compliance API).

  - `ClaudeArtifactInviteCreated object`

    A member invited (or re-invited) an email address outside the organization to an artifact; recorded in the artifact owner's organization with the inviting member as the actor.

    - `type: optional "claude_artifact_invite_created"`

      default: claude_artifact_invite_created

    - `actor: APIActor or UserActor or UnauthenticatedUserActor or 9 more`

      - `APIActor object`

        - `type: optional "api_actor"`

          default: api_actor

        - `api_key_id: string`

        - `ip_address: string`

        - `user_agent: string`

      - `UserActor object`

        - `type: optional "user_actor"`

          default: user_actor

        - `email_address: string`

          format: email

        - `ip_address: string`

        - `user_agent: string`

        - `user_id: string`

      - `UnauthenticatedUserActor object`

        - `type: optional "unauthenticated_user_actor"`

          default: unauthenticated_user_actor

        - `ip_address: string`

        - `user_agent: string`

        - `unauthenticated_email_address: optional string or null`

          format: email

      - `AnthropicActor object`

        - `type: optional "anthropic_actor"`

          default: anthropic_actor

        - `email_address: optional string or null`

          format: email

      - `SystemActor object`

        Automated background processing performed by Anthropic systems, acting
        without a user or customer credential.

        - `type: optional "system_actor"`

          default: system_actor

        - `service: optional string or null`

          Name of the automated process that performed the action, when known.

      - `AgentActor object`

        An agent acting under its own identity rather than a user's.

        - `type: optional "agent_actor"`

          default: agent_actor

        - `agent_id: string`

          The agent's ID, such as "cagt_01HX...".

      - `AdminAPIKeyActor object`

        - `type: optional "admin_api_key_actor"`

          default: admin_api_key_actor

        - `admin_api_key_id: string`

        - `ip_address: string`

        - `user_agent: string`

      - `ServiceAccountActor object`

        - `type: optional "service_account_actor"`

          default: service_account_actor

        - `ip_address: string`

        - `service_account_id: string`

        - `user_agent: string`

      - `ScimDirectorySyncActor object`

        - `type: optional "scim_directory_sync_actor"`

          default: scim_directory_sync_actor

        - `directory_id: string`

        - `workos_event_id: string`

        - `idp_connection_type: optional string or null`

      - `FederatedIdentityActor object`

        A federated external workload authenticated via a verified OIDC token.

        Carries the verified issuer, subject, and audience claims from the
        presented JWT.

        - `type: optional "federated_identity_actor"`

          default: federated_identity_actor

        - `issuer: string`

        - `subject: string`

        - `audience: optional array of string`

        - `ip_address: optional string or null`

        - `user_agent: optional string or null`

      - `FederatedActor object`

        An external identity asserted by a trusted provider — a cloud-provider
        gateway or a customer-registered federation issuer — acting without an
        Anthropic-provisioned account or service account.

        - `type: optional "federated_actor"`

          default: federated_actor

        - `provider: Aws or Azure or Gcp or Oidc`

          - `Aws object`

            Asserting party: the AWS account the organization is bound to.

            - `type: optional "aws"`

              default: aws

            - `account_id: string`

            - `signed_principal: string`

              The AWS-signed ARN of the IAM principal that requested the token.

          - `Azure object`

            Asserting party: the Azure subscription the organization is bound to.

            - `type: optional "azure"`

              default: azure

            - `subscription_id: string`

          - `Gcp object`

            Asserting party: the GCP project the organization is bound to.

            - `type: optional "gcp"`

              default: gcp

            - `project_number: string`

          - `Oidc object`

            Asserting party: a customer-registered OIDC federation issuer.

            - `type: optional "oidc"`

              default: oidc

            - `issuer: optional string or null`

              The federation issuer's URL. Null when the presented credential failed verification.

        - `ip_address: optional string or null`

        - `subject: optional string or null`

          The provider's verified identifier for the caller; its form depends on the provider.

        - `user_agent: optional string or null`

      - `AttestedDeviceActor object`

        An attested mobile device authenticated via Apple App Attest.

        - `type: optional "attested_device_actor"`

          default: attested_device_actor

        - `external_client_id: string`

        - `kid_hash: string`

        - `ip_address: optional string or null`

        - `user_agent: optional string or null`

    - `claude_artifact_id: string`

      Tagged ID of the artifact the invitation is for.

    - `claude_artifact_invite_id: string`

      Tagged ID of the invitation; the same ID appears on the accepted, role-updated and revoked activities for this invitation, including a later re-invitation of the same address, unless it was accepted with an account that has a different address.

    - `invitee_email: string`

      Email address the invitation was sent to.

    - `role: string`

      The access level the invitation grants, for example `reader`.

    - `id: optional string`

      Unique identifier for the activity e.g. 'activity_abcd1234'

    - `created_at: optional string`

      When this activity occurred.

      format: date-time

    - `organization_id: optional string or null`

      Organization ID this activity is associated with

    - `organization_uuid: optional string or null`

      Organization UUID where the activity occurred. Null when the activity is not tied to an organization (for example, login and logout events or calls to the Compliance API).

  - `ClaudeArtifactInviteRevoked object`

    A member withdrew an invitation to an artifact for someone outside the organization, removing any access that invitation had granted; recorded in the artifact owner's organization with that member as the actor.

    - `type: optional "claude_artifact_invite_revoked"`

      default: claude_artifact_invite_revoked

    - `actor: APIActor or UserActor or UnauthenticatedUserActor or 9 more`

      - `APIActor object`

        - `type: optional "api_actor"`

          default: api_actor

        - `api_key_id: string`

        - `ip_address: string`

        - `user_agent: string`

      - `UserActor object`

        - `type: optional "user_actor"`

          default: user_actor

        - `email_address: string`

          format: email

        - `ip_address: string`

        - `user_agent: string`

        - `user_id: string`

      - `UnauthenticatedUserActor object`

        - `type: optional "unauthenticated_user_actor"`

          default: unauthenticated_user_actor

        - `ip_address: string`

        - `user_agent: string`

        - `unauthenticated_email_address: optional string or null`

          format: email

      - `AnthropicActor object`

        - `type: optional "anthropic_actor"`

          default: anthropic_actor

        - `email_address: optional string or null`

          format: email

      - `SystemActor object`

        Automated background processing performed by Anthropic systems, acting
        without a user or customer credential.

        - `type: optional "system_actor"`

          default: system_actor

        - `service: optional string or null`

          Name of the automated process that performed the action, when known.

      - `AgentActor object`

        An agent acting under its own identity rather than a user's.

        - `type: optional "agent_actor"`

          default: agent_actor

        - `agent_id: string`

          The agent's ID, such as "cagt_01HX...".

      - `AdminAPIKeyActor object`

        - `type: optional "admin_api_key_actor"`

          default: admin_api_key_actor

        - `admin_api_key_id: string`

        - `ip_address: string`

        - `user_agent: string`

      - `ServiceAccountActor object`

        - `type: optional "service_account_actor"`

          default: service_account_actor

        - `ip_address: string`

        - `service_account_id: string`

        - `user_agent: string`

      - `ScimDirectorySyncActor object`

        - `type: optional "scim_directory_sync_actor"`

          default: scim_directory_sync_actor

        - `directory_id: string`

        - `workos_event_id: string`

        - `idp_connection_type: optional string or null`

      - `FederatedIdentityActor object`

        A federated external workload authenticated via a verified OIDC token.

        Carries the verified issuer, subject, and audience claims from the
        presented JWT.

        - `type: optional "federated_identity_actor"`

          default: federated_identity_actor

        - `issuer: string`

        - `subject: string`

        - `audience: optional array of string`

        - `ip_address: optional string or null`

        - `user_agent: optional string or null`

      - `FederatedActor object`

        An external identity asserted by a trusted provider — a cloud-provider
        gateway or a customer-registered federation issuer — acting without an
        Anthropic-provisioned account or service account.

        - `type: optional "federated_actor"`

          default: federated_actor

        - `provider: Aws or Azure or Gcp or Oidc`

          - `Aws object`

            Asserting party: the AWS account the organization is bound to.

            - `type: optional "aws"`

              default: aws

            - `account_id: string`

            - `signed_principal: string`

              The AWS-signed ARN of the IAM principal that requested the token.

          - `Azure object`

            Asserting party: the Azure subscription the organization is bound to.

            - `type: optional "azure"`

              default: azure

            - `subscription_id: string`

          - `Gcp object`

            Asserting party: the GCP project the organization is bound to.

            - `type: optional "gcp"`

              default: gcp

            - `project_number: string`

          - `Oidc object`

            Asserting party: a customer-registered OIDC federation issuer.

            - `type: optional "oidc"`

              default: oidc

            - `issuer: optional string or null`

              The federation issuer's URL. Null when the presented credential failed verification.

        - `ip_address: optional string or null`

        - `subject: optional string or null`

          The provider's verified identifier for the caller; its form depends on the provider.

        - `user_agent: optional string or null`

      - `AttestedDeviceActor object`

        An attested mobile device authenticated via Apple App Attest.

        - `type: optional "attested_device_actor"`

          default: attested_device_actor

        - `external_client_id: string`

        - `kid_hash: string`

        - `ip_address: optional string or null`

        - `user_agent: optional string or null`

    - `claude_artifact_id: string`

      Tagged ID of the artifact the invitation was for.

    - `claude_artifact_invite_id: string`

      Tagged ID of the invitation that was withdrawn.

    - `invitee_email: string`

      Email address the invitation was sent to. If it was accepted with an account that has a different address, this is a placeholder ending in `@accepted-by-link.invalid`, and the created activity with the same invitation ID has the address.

    - `role: string`

      The access level the invitation granted, for example `reader`.

    - `id: optional string`

      Unique identifier for the activity e.g. 'activity_abcd1234'

    - `created_at: optional string`

      When this activity occurred.

      format: date-time

    - `invitee_user_id: optional string or null`

      Tagged user ID of the account outside the organization that had accepted the invitation; absent when it was withdrawn before anyone accepted.

    - `organization_id: optional string or null`

      Organization ID this activity is associated with

    - `organization_uuid: optional string or null`

      Organization UUID where the activity occurred. Null when the activity is not tied to an organization (for example, login and logout events or calls to the Compliance API).

  - `ClaudeArtifactInviteRoleUpdated object`

    A member changed the access level of an email invitation to an artifact for someone outside the organization, whether the invitation was still pending or had been accepted; recorded in the artifact owner's organization with that member as the actor.

    - `type: optional "claude_artifact_invite_role_updated"`

      default: claude_artifact_invite_role_updated

    - `actor: APIActor or UserActor or UnauthenticatedUserActor or 9 more`

      - `APIActor object`

        - `type: optional "api_actor"`

          default: api_actor

        - `api_key_id: string`

        - `ip_address: string`

        - `user_agent: string`

      - `UserActor object`

        - `type: optional "user_actor"`

          default: user_actor

        - `email_address: string`

          format: email

        - `ip_address: string`

        - `user_agent: string`

        - `user_id: string`

      - `UnauthenticatedUserActor object`

        - `type: optional "unauthenticated_user_actor"`

          default: unauthenticated_user_actor

        - `ip_address: string`

        - `user_agent: string`

        - `unauthenticated_email_address: optional string or null`

          format: email

      - `AnthropicActor object`

        - `type: optional "anthropic_actor"`

          default: anthropic_actor

        - `email_address: optional string or null`

          format: email

      - `SystemActor object`

        Automated background processing performed by Anthropic systems, acting
        without a user or customer credential.

        - `type: optional "system_actor"`

          default: system_actor

        - `service: optional string or null`

          Name of the automated process that performed the action, when known.

      - `AgentActor object`

        An agent acting under its own identity rather than a user's.

        - `type: optional "agent_actor"`

          default: agent_actor

        - `agent_id: string`

          The agent's ID, such as "cagt_01HX...".

      - `AdminAPIKeyActor object`

        - `type: optional "admin_api_key_actor"`

          default: admin_api_key_actor

        - `admin_api_key_id: string`

        - `ip_address: string`

        - `user_agent: string`

      - `ServiceAccountActor object`

        - `type: optional "service_account_actor"`

          default: service_account_actor

        - `ip_address: string`

        - `service_account_id: string`

        - `user_agent: string`

      - `ScimDirectorySyncActor object`

        - `type: optional "scim_directory_sync_actor"`

          default: scim_directory_sync_actor

        - `directory_id: string`

        - `workos_event_id: string`

        - `idp_connection_type: optional string or null`

      - `FederatedIdentityActor object`

        A federated external workload authenticated via a verified OIDC token.

        Carries the verified issuer, subject, and audience claims from the
        presented JWT.

        - `type: optional "federated_identity_actor"`

          default: federated_identity_actor

        - `issuer: string`

        - `subject: string`

        - `audience: optional array of string`

        - `ip_address: optional string or null`

        - `user_agent: optional string or null`

      - `FederatedActor object`

        An external identity asserted by a trusted provider — a cloud-provider
        gateway or a customer-registered federation issuer — acting without an
        Anthropic-provisioned account or service account.

        - `type: optional "federated_actor"`

          default: federated_actor

        - `provider: Aws or Azure or Gcp or Oidc`

          - `Aws object`

            Asserting party: the AWS account the organization is bound to.

            - `type: optional "aws"`

              default: aws

            - `account_id: string`

            - `signed_principal: string`

              The AWS-signed ARN of the IAM principal that requested the token.

          - `Azure object`

            Asserting party: the Azure subscription the organization is bound to.

            - `type: optional "azure"`

              default: azure

            - `subscription_id: string`

          - `Gcp object`

            Asserting party: the GCP project the organization is bound to.

            - `type: optional "gcp"`

              default: gcp

            - `project_number: string`

          - `Oidc object`

            Asserting party: a customer-registered OIDC federation issuer.

            - `type: optional "oidc"`

              default: oidc

            - `issuer: optional string or null`

              The federation issuer's URL. Null when the presented credential failed verification.

        - `ip_address: optional string or null`

        - `subject: optional string or null`

          The provider's verified identifier for the caller; its form depends on the provider.

        - `user_agent: optional string or null`

      - `AttestedDeviceActor object`

        An attested mobile device authenticated via Apple App Attest.

        - `type: optional "attested_device_actor"`

          default: attested_device_actor

        - `external_client_id: string`

        - `kid_hash: string`

        - `ip_address: optional string or null`

        - `user_agent: optional string or null`

    - `claude_artifact_id: string`

      Tagged ID of the artifact the invitation is for.

    - `claude_artifact_invite_id: string`

      Tagged ID of the invitation whose access level was changed.

    - `invitee_email: string`

      Email address the invitation was sent to. If it was accepted with an account that has a different address, this is a placeholder ending in `@accepted-by-link.invalid`, and the created activity with the same invitation ID has the address.

    - `role: string`

      The access level the invitation grants after the change, for example `reader`.

    - `id: optional string`

      Unique identifier for the activity e.g. 'activity_abcd1234'

    - `created_at: optional string`

      When this activity occurred.

      format: date-time

    - `invitee_user_id: optional string or null`

      Tagged user ID of the account outside the organization that had accepted the invitation; absent while the invitation is pending.

    - `organization_id: optional string or null`

      Organization ID this activity is associated with

    - `organization_uuid: optional string or null`

      Organization UUID where the activity occurred. Null when the activity is not tied to an organization (for example, login and logout events or calls to the Compliance API).

    - `previous_role: optional string or null`

      The access level the invitation granted before the change, for example `commenter`.

  - `ClaudeArtifactListingLockUpdated object`

    An organization admin locked an artifact as unlisted, so that its owner cannot list it again, or removed the lock. A lock does not change who can open the artifact.

    - `type: optional "claude_artifact_listing_lock_updated"`

      default: claude_artifact_listing_lock_updated

    - `action: "locked" or "unlocked" or "unspecified"`

      Whether the artifact was locked or unlocked.

      - `"locked"`

      - `"unlocked"`

      - `"unspecified"`

    - `actor: APIActor or UserActor or UnauthenticatedUserActor or 9 more`

      - `APIActor object`

        - `type: optional "api_actor"`

          default: api_actor

        - `api_key_id: string`

        - `ip_address: string`

        - `user_agent: string`

      - `UserActor object`

        - `type: optional "user_actor"`

          default: user_actor

        - `email_address: string`

          format: email

        - `ip_address: string`

        - `user_agent: string`

        - `user_id: string`

      - `UnauthenticatedUserActor object`

        - `type: optional "unauthenticated_user_actor"`

          default: unauthenticated_user_actor

        - `ip_address: string`

        - `user_agent: string`

        - `unauthenticated_email_address: optional string or null`

          format: email

      - `AnthropicActor object`

        - `type: optional "anthropic_actor"`

          default: anthropic_actor

        - `email_address: optional string or null`

          format: email

      - `SystemActor object`

        Automated background processing performed by Anthropic systems, acting
        without a user or customer credential.

        - `type: optional "system_actor"`

          default: system_actor

        - `service: optional string or null`

          Name of the automated process that performed the action, when known.

      - `AgentActor object`

        An agent acting under its own identity rather than a user's.

        - `type: optional "agent_actor"`

          default: agent_actor

        - `agent_id: string`

          The agent's ID, such as "cagt_01HX...".

      - `AdminAPIKeyActor object`

        - `type: optional "admin_api_key_actor"`

          default: admin_api_key_actor

        - `admin_api_key_id: string`

        - `ip_address: string`

        - `user_agent: string`

      - `ServiceAccountActor object`

        - `type: optional "service_account_actor"`

          default: service_account_actor

        - `ip_address: string`

        - `service_account_id: string`

        - `user_agent: string`

      - `ScimDirectorySyncActor object`

        - `type: optional "scim_directory_sync_actor"`

          default: scim_directory_sync_actor

        - `directory_id: string`

        - `workos_event_id: string`

        - `idp_connection_type: optional string or null`

      - `FederatedIdentityActor object`

        A federated external workload authenticated via a verified OIDC token.

        Carries the verified issuer, subject, and audience claims from the
        presented JWT.

        - `type: optional "federated_identity_actor"`

          default: federated_identity_actor

        - `issuer: string`

        - `subject: string`

        - `audience: optional array of string`

        - `ip_address: optional string or null`

        - `user_agent: optional string or null`

      - `FederatedActor object`

        An external identity asserted by a trusted provider — a cloud-provider
        gateway or a customer-registered federation issuer — acting without an
        Anthropic-provisioned account or service account.

        - `type: optional "federated_actor"`

          default: federated_actor

        - `provider: Aws or Azure or Gcp or Oidc`

          - `Aws object`

            Asserting party: the AWS account the organization is bound to.

            - `type: optional "aws"`

              default: aws

            - `account_id: string`

            - `signed_principal: string`

              The AWS-signed ARN of the IAM principal that requested the token.

          - `Azure object`

            Asserting party: the Azure subscription the organization is bound to.

            - `type: optional "azure"`

              default: azure

            - `subscription_id: string`

          - `Gcp object`

            Asserting party: the GCP project the organization is bound to.

            - `type: optional "gcp"`

              default: gcp

            - `project_number: string`

          - `Oidc object`

            Asserting party: a customer-registered OIDC federation issuer.

            - `type: optional "oidc"`

              default: oidc

            - `issuer: optional string or null`

              The federation issuer's URL. Null when the presented credential failed verification.

        - `ip_address: optional string or null`

        - `subject: optional string or null`

          The provider's verified identifier for the caller; its form depends on the provider.

        - `user_agent: optional string or null`

      - `AttestedDeviceActor object`

        An attested mobile device authenticated via Apple App Attest.

        - `type: optional "attested_device_actor"`

          default: attested_device_actor

        - `external_client_id: string`

        - `kid_hash: string`

        - `ip_address: optional string or null`

        - `user_agent: optional string or null`

    - `claude_artifact_id: string`

      Tagged ID of the artifact that was locked or unlocked.

    - `id: optional string`

      Unique identifier for the activity e.g. 'activity_abcd1234'

    - `created_at: optional string`

      When this activity occurred.

      format: date-time

    - `organization_id: optional string or null`

      Organization ID this activity is associated with

    - `organization_uuid: optional string or null`

      Organization UUID where the activity occurred. Null when the activity is not tied to an organization (for example, login and logout events or calls to the Compliance API).

  - `ClaudeArtifactMoved object`

    An artifact was moved into, out of or between folders, by its owner or by someone else, whether or not a folder is shared; an artifact that leaves its folder as part of another event, such as its own deletion or the erasure of an account, might not be recorded as a move.

    - `type: optional "claude_artifact_moved"`

      default: claude_artifact_moved

    - `actor: APIActor or UserActor or UnauthenticatedUserActor or 9 more`

      - `APIActor object`

        - `type: optional "api_actor"`

          default: api_actor

        - `api_key_id: string`

        - `ip_address: string`

        - `user_agent: string`

      - `UserActor object`

        - `type: optional "user_actor"`

          default: user_actor

        - `email_address: string`

          format: email

        - `ip_address: string`

        - `user_agent: string`

        - `user_id: string`

      - `UnauthenticatedUserActor object`

        - `type: optional "unauthenticated_user_actor"`

          default: unauthenticated_user_actor

        - `ip_address: string`

        - `user_agent: string`

        - `unauthenticated_email_address: optional string or null`

          format: email

      - `AnthropicActor object`

        - `type: optional "anthropic_actor"`

          default: anthropic_actor

        - `email_address: optional string or null`

          format: email

      - `SystemActor object`

        Automated background processing performed by Anthropic systems, acting
        without a user or customer credential.

        - `type: optional "system_actor"`

          default: system_actor

        - `service: optional string or null`

          Name of the automated process that performed the action, when known.

      - `AgentActor object`

        An agent acting under its own identity rather than a user's.

        - `type: optional "agent_actor"`

          default: agent_actor

        - `agent_id: string`

          The agent's ID, such as "cagt_01HX...".

      - `AdminAPIKeyActor object`

        - `type: optional "admin_api_key_actor"`

          default: admin_api_key_actor

        - `admin_api_key_id: string`

        - `ip_address: string`

        - `user_agent: string`

      - `ServiceAccountActor object`

        - `type: optional "service_account_actor"`

          default: service_account_actor

        - `ip_address: string`

        - `service_account_id: string`

        - `user_agent: string`

      - `ScimDirectorySyncActor object`

        - `type: optional "scim_directory_sync_actor"`

          default: scim_directory_sync_actor

        - `directory_id: string`

        - `workos_event_id: string`

        - `idp_connection_type: optional string or null`

      - `FederatedIdentityActor object`

        A federated external workload authenticated via a verified OIDC token.

        Carries the verified issuer, subject, and audience claims from the
        presented JWT.

        - `type: optional "federated_identity_actor"`

          default: federated_identity_actor

        - `issuer: string`

        - `subject: string`

        - `audience: optional array of string`

        - `ip_address: optional string or null`

        - `user_agent: optional string or null`

      - `FederatedActor object`

        An external identity asserted by a trusted provider — a cloud-provider
        gateway or a customer-registered federation issuer — acting without an
        Anthropic-provisioned account or service account.

        - `type: optional "federated_actor"`

          default: federated_actor

        - `provider: Aws or Azure or Gcp or Oidc`

          - `Aws object`

            Asserting party: the AWS account the organization is bound to.

            - `type: optional "aws"`

              default: aws

            - `account_id: string`

            - `signed_principal: string`

              The AWS-signed ARN of the IAM principal that requested the token.

          - `Azure object`

            Asserting party: the Azure subscription the organization is bound to.

            - `type: optional "azure"`

              default: azure

            - `subscription_id: string`

          - `Gcp object`

            Asserting party: the GCP project the organization is bound to.

            - `type: optional "gcp"`

              default: gcp

            - `project_number: string`

          - `Oidc object`

            Asserting party: a customer-registered OIDC federation issuer.

            - `type: optional "oidc"`

              default: oidc

            - `issuer: optional string or null`

              The federation issuer's URL. Null when the presented credential failed verification.

        - `ip_address: optional string or null`

        - `subject: optional string or null`

          The provider's verified identifier for the caller; its form depends on the provider.

        - `user_agent: optional string or null`

      - `AttestedDeviceActor object`

        An attested mobile device authenticated via Apple App Attest.

        - `type: optional "attested_device_actor"`

          default: attested_device_actor

        - `external_client_id: string`

        - `kid_hash: string`

        - `ip_address: optional string or null`

        - `user_agent: optional string or null`

    - `claude_artifact_id: string`

      Tagged ID of the artifact that was moved.

    - `id: optional string`

      Unique identifier for the activity e.g. 'activity_abcd1234'

    - `created_at: optional string`

      When this activity occurred.

      format: date-time

    - `member_gained_count: optional number or null`

      The number of people with whom the folder holding the artifact, or a folder containing that folder, was individually shared after the move and none was before; people reached only through a group or organization-wide sharing are not counted, so zero does not mean that nobody gained access, and all four counts are absent when they could not be determined.

    - `member_lost_count: optional number or null`

      The number of people with whom the folder holding the artifact, or a folder containing that folder, was individually shared before the move and none was after; people who had access only through a group or organization-wide sharing are not counted, so zero does not mean that nobody lost access, and those counted may still have access to the artifact another way.

    - `member_lowered_count: optional number or null`

      The number of people whose individually shared access level, through the folder holding the artifact and the folders containing that folder, was lower after the move than before.

    - `member_raised_count: optional number or null`

      The number of people whose individually shared access level, through the folder holding the artifact and the folders containing that folder, was higher after the move than before.

    - `moved_by_owner: optional boolean or null`

      True when the person who moved the artifact was its owner, false when it was someone else.

    - `organization_id: optional string or null`

      Organization ID this activity is associated with

    - `organization_uuid: optional string or null`

      Organization UUID where the activity occurred. Null when the activity is not tied to an organization (for example, login and logout events or calls to the Compliance API).

    - `parent_claude_artifact_folder_id: optional string or null`

      Tagged ID ("cfld_...") of the folder the artifact was in after the move; absent when it was left in no folder.

    - `previous_parent_claude_artifact_folder_id: optional string or null`

      Tagged ID ("cfld_...") of the folder the artifact was in before the move; absent when it was in no folder, or when that could not be determined.

  - `ClaudeArtifactOrganizationPinUpdated object`

    An artifact was pinned so that members see it first among the organization's shared artifacts, or the pin was removed. Pinning does not change who can open the artifact.

    - `type: optional "claude_artifact_organization_pin_updated"`

      default: claude_artifact_organization_pin_updated

    - `action: "pinned" or "unpinned" or "unspecified"`

      Whether the artifact was pinned or unpinned.

      - `"pinned"`

      - `"unpinned"`

      - `"unspecified"`

    - `actor: APIActor or UserActor or UnauthenticatedUserActor or 9 more`

      - `APIActor object`

        - `type: optional "api_actor"`

          default: api_actor

        - `api_key_id: string`

        - `ip_address: string`

        - `user_agent: string`

      - `UserActor object`

        - `type: optional "user_actor"`

          default: user_actor

        - `email_address: string`

          format: email

        - `ip_address: string`

        - `user_agent: string`

        - `user_id: string`

      - `UnauthenticatedUserActor object`

        - `type: optional "unauthenticated_user_actor"`

          default: unauthenticated_user_actor

        - `ip_address: string`

        - `user_agent: string`

        - `unauthenticated_email_address: optional string or null`

          format: email

      - `AnthropicActor object`

        - `type: optional "anthropic_actor"`

          default: anthropic_actor

        - `email_address: optional string or null`

          format: email

      - `SystemActor object`

        Automated background processing performed by Anthropic systems, acting
        without a user or customer credential.

        - `type: optional "system_actor"`

          default: system_actor

        - `service: optional string or null`

          Name of the automated process that performed the action, when known.

      - `AgentActor object`

        An agent acting under its own identity rather than a user's.

        - `type: optional "agent_actor"`

          default: agent_actor

        - `agent_id: string`

          The agent's ID, such as "cagt_01HX...".

      - `AdminAPIKeyActor object`

        - `type: optional "admin_api_key_actor"`

          default: admin_api_key_actor

        - `admin_api_key_id: string`

        - `ip_address: string`

        - `user_agent: string`

      - `ServiceAccountActor object`

        - `type: optional "service_account_actor"`

          default: service_account_actor

        - `ip_address: string`

        - `service_account_id: string`

        - `user_agent: string`

      - `ScimDirectorySyncActor object`

        - `type: optional "scim_directory_sync_actor"`

          default: scim_directory_sync_actor

        - `directory_id: string`

        - `workos_event_id: string`

        - `idp_connection_type: optional string or null`

      - `FederatedIdentityActor object`

        A federated external workload authenticated via a verified OIDC token.

        Carries the verified issuer, subject, and audience claims from the
        presented JWT.

        - `type: optional "federated_identity_actor"`

          default: federated_identity_actor

        - `issuer: string`

        - `subject: string`

        - `audience: optional array of string`

        - `ip_address: optional string or null`

        - `user_agent: optional string or null`

      - `FederatedActor object`

        An external identity asserted by a trusted provider — a cloud-provider
        gateway or a customer-registered federation issuer — acting without an
        Anthropic-provisioned account or service account.

        - `type: optional "federated_actor"`

          default: federated_actor

        - `provider: Aws or Azure or Gcp or Oidc`

          - `Aws object`

            Asserting party: the AWS account the organization is bound to.

            - `type: optional "aws"`

              default: aws

            - `account_id: string`

            - `signed_principal: string`

              The AWS-signed ARN of the IAM principal that requested the token.

          - `Azure object`

            Asserting party: the Azure subscription the organization is bound to.

            - `type: optional "azure"`

              default: azure

            - `subscription_id: string`

          - `Gcp object`

            Asserting party: the GCP project the organization is bound to.

            - `type: optional "gcp"`

              default: gcp

            - `project_number: string`

          - `Oidc object`

            Asserting party: a customer-registered OIDC federation issuer.

            - `type: optional "oidc"`

              default: oidc

            - `issuer: optional string or null`

              The federation issuer's URL. Null when the presented credential failed verification.

        - `ip_address: optional string or null`

        - `subject: optional string or null`

          The provider's verified identifier for the caller; its form depends on the provider.

        - `user_agent: optional string or null`

      - `AttestedDeviceActor object`

        An attested mobile device authenticated via Apple App Attest.

        - `type: optional "attested_device_actor"`

          default: attested_device_actor

        - `external_client_id: string`

        - `kid_hash: string`

        - `ip_address: optional string or null`

        - `user_agent: optional string or null`

    - `claude_artifact_id: string`

      Tagged ID of the artifact that was pinned or unpinned.

    - `id: optional string`

      Unique identifier for the activity e.g. 'activity_abcd1234'

    - `created_at: optional string`

      When this activity occurred.

      format: date-time

    - `group_id: optional string or null`

      Tagged ID of the group the pin is for; absent when it is for the whole organization.

    - `organization_id: optional string or null`

      Organization ID this activity is associated with

    - `organization_uuid: optional string or null`

      Organization UUID where the activity occurred. Null when the activity is not tied to an organization (for example, login and logout events or calls to the Compliance API).

  - `ClaudeArtifactPartnerSendRequested object`

    A member used "Send to" on an artifact to ask Claude to make a copy in a partner application, whether or not Claude made it; the member's Claude app reports these requests, and some may not be recorded.

    - `type: optional "claude_artifact_partner_send_requested"`

      default: claude_artifact_partner_send_requested

    - `actor: APIActor or UserActor or UnauthenticatedUserActor or 9 more`

      - `APIActor object`

        - `type: optional "api_actor"`

          default: api_actor

        - `api_key_id: string`

        - `ip_address: string`

        - `user_agent: string`

      - `UserActor object`

        - `type: optional "user_actor"`

          default: user_actor

        - `email_address: string`

          format: email

        - `ip_address: string`

        - `user_agent: string`

        - `user_id: string`

      - `UnauthenticatedUserActor object`

        - `type: optional "unauthenticated_user_actor"`

          default: unauthenticated_user_actor

        - `ip_address: string`

        - `user_agent: string`

        - `unauthenticated_email_address: optional string or null`

          format: email

      - `AnthropicActor object`

        - `type: optional "anthropic_actor"`

          default: anthropic_actor

        - `email_address: optional string or null`

          format: email

      - `SystemActor object`

        Automated background processing performed by Anthropic systems, acting
        without a user or customer credential.

        - `type: optional "system_actor"`

          default: system_actor

        - `service: optional string or null`

          Name of the automated process that performed the action, when known.

      - `AgentActor object`

        An agent acting under its own identity rather than a user's.

        - `type: optional "agent_actor"`

          default: agent_actor

        - `agent_id: string`

          The agent's ID, such as "cagt_01HX...".

      - `AdminAPIKeyActor object`

        - `type: optional "admin_api_key_actor"`

          default: admin_api_key_actor

        - `admin_api_key_id: string`

        - `ip_address: string`

        - `user_agent: string`

      - `ServiceAccountActor object`

        - `type: optional "service_account_actor"`

          default: service_account_actor

        - `ip_address: string`

        - `service_account_id: string`

        - `user_agent: string`

      - `ScimDirectorySyncActor object`

        - `type: optional "scim_directory_sync_actor"`

          default: scim_directory_sync_actor

        - `directory_id: string`

        - `workos_event_id: string`

        - `idp_connection_type: optional string or null`

      - `FederatedIdentityActor object`

        A federated external workload authenticated via a verified OIDC token.

        Carries the verified issuer, subject, and audience claims from the
        presented JWT.

        - `type: optional "federated_identity_actor"`

          default: federated_identity_actor

        - `issuer: string`

        - `subject: string`

        - `audience: optional array of string`

        - `ip_address: optional string or null`

        - `user_agent: optional string or null`

      - `FederatedActor object`

        An external identity asserted by a trusted provider — a cloud-provider
        gateway or a customer-registered federation issuer — acting without an
        Anthropic-provisioned account or service account.

        - `type: optional "federated_actor"`

          default: federated_actor

        - `provider: Aws or Azure or Gcp or Oidc`

          - `Aws object`

            Asserting party: the AWS account the organization is bound to.

            - `type: optional "aws"`

              default: aws

            - `account_id: string`

            - `signed_principal: string`

              The AWS-signed ARN of the IAM principal that requested the token.

          - `Azure object`

            Asserting party: the Azure subscription the organization is bound to.

            - `type: optional "azure"`

              default: azure

            - `subscription_id: string`

          - `Gcp object`

            Asserting party: the GCP project the organization is bound to.

            - `type: optional "gcp"`

              default: gcp

            - `project_number: string`

          - `Oidc object`

            Asserting party: a customer-registered OIDC federation issuer.

            - `type: optional "oidc"`

              default: oidc

            - `issuer: optional string or null`

              The federation issuer's URL. Null when the presented credential failed verification.

        - `ip_address: optional string or null`

        - `subject: optional string or null`

          The provider's verified identifier for the caller; its form depends on the provider.

        - `user_agent: optional string or null`

      - `AttestedDeviceActor object`

        An attested mobile device authenticated via Apple App Attest.

        - `type: optional "attested_device_actor"`

          default: attested_device_actor

        - `external_client_id: string`

        - `kid_hash: string`

        - `ip_address: optional string or null`

        - `user_agent: optional string or null`

    - `claude_artifact_id: string`

      Tagged ID of the artifact.

    - `partner_mcp_directory_server_id: string`

      Tagged ID of the partner's MCP directory listing (the listing's public ID), as reported by the member's Claude app. It is not independently verified.

    - `id: optional string`

      Unique identifier for the activity e.g. 'activity_abcd1234'

    - `created_at: optional string`

      When this activity occurred.

      format: date-time

    - `organization_id: optional string or null`

      Organization ID this activity is associated with

    - `organization_uuid: optional string or null`

      Organization UUID where the activity occurred. Null when the activity is not tied to an organization (for example, login and logout events or calls to the Compliance API).

  - `ClaudeArtifactSentToPartner object`

    A member sent an export of an artifact to a partner application ("Send to …" on the artifact; a partner is a third-party application listed in Claude's connector directory): a file exported from the artifact was made available over a temporary link for the chosen partner to fetch. One activity is recorded per send, in the artifact owner's organization with the sending member as actor, whether or not the partner then retrieved the file; the partner's own import of the file is not part of this record. The file's name and contents are not recorded.

    - `type: optional "claude_artifact_sent_to_partner"`

      default: claude_artifact_sent_to_partner

    - `actor: APIActor or UserActor or UnauthenticatedUserActor or 9 more`

      - `APIActor object`

        - `type: optional "api_actor"`

          default: api_actor

        - `api_key_id: string`

        - `ip_address: string`

        - `user_agent: string`

      - `UserActor object`

        - `type: optional "user_actor"`

          default: user_actor

        - `email_address: string`

          format: email

        - `ip_address: string`

        - `user_agent: string`

        - `user_id: string`

      - `UnauthenticatedUserActor object`

        - `type: optional "unauthenticated_user_actor"`

          default: unauthenticated_user_actor

        - `ip_address: string`

        - `user_agent: string`

        - `unauthenticated_email_address: optional string or null`

          format: email

      - `AnthropicActor object`

        - `type: optional "anthropic_actor"`

          default: anthropic_actor

        - `email_address: optional string or null`

          format: email

      - `SystemActor object`

        Automated background processing performed by Anthropic systems, acting
        without a user or customer credential.

        - `type: optional "system_actor"`

          default: system_actor

        - `service: optional string or null`

          Name of the automated process that performed the action, when known.

      - `AgentActor object`

        An agent acting under its own identity rather than a user's.

        - `type: optional "agent_actor"`

          default: agent_actor

        - `agent_id: string`

          The agent's ID, such as "cagt_01HX...".

      - `AdminAPIKeyActor object`

        - `type: optional "admin_api_key_actor"`

          default: admin_api_key_actor

        - `admin_api_key_id: string`

        - `ip_address: string`

        - `user_agent: string`

      - `ServiceAccountActor object`

        - `type: optional "service_account_actor"`

          default: service_account_actor

        - `ip_address: string`

        - `service_account_id: string`

        - `user_agent: string`

      - `ScimDirectorySyncActor object`

        - `type: optional "scim_directory_sync_actor"`

          default: scim_directory_sync_actor

        - `directory_id: string`

        - `workos_event_id: string`

        - `idp_connection_type: optional string or null`

      - `FederatedIdentityActor object`

        A federated external workload authenticated via a verified OIDC token.

        Carries the verified issuer, subject, and audience claims from the
        presented JWT.

        - `type: optional "federated_identity_actor"`

          default: federated_identity_actor

        - `issuer: string`

        - `subject: string`

        - `audience: optional array of string`

        - `ip_address: optional string or null`

        - `user_agent: optional string or null`

      - `FederatedActor object`

        An external identity asserted by a trusted provider — a cloud-provider
        gateway or a customer-registered federation issuer — acting without an
        Anthropic-provisioned account or service account.

        - `type: optional "federated_actor"`

          default: federated_actor

        - `provider: Aws or Azure or Gcp or Oidc`

          - `Aws object`

            Asserting party: the AWS account the organization is bound to.

            - `type: optional "aws"`

              default: aws

            - `account_id: string`

            - `signed_principal: string`

              The AWS-signed ARN of the IAM principal that requested the token.

          - `Azure object`

            Asserting party: the Azure subscription the organization is bound to.

            - `type: optional "azure"`

              default: azure

            - `subscription_id: string`

          - `Gcp object`

            Asserting party: the GCP project the organization is bound to.

            - `type: optional "gcp"`

              default: gcp

            - `project_number: string`

          - `Oidc object`

            Asserting party: a customer-registered OIDC federation issuer.

            - `type: optional "oidc"`

              default: oidc

            - `issuer: optional string or null`

              The federation issuer's URL. Null when the presented credential failed verification.

        - `ip_address: optional string or null`

        - `subject: optional string or null`

          The provider's verified identifier for the caller; its form depends on the provider.

        - `user_agent: optional string or null`

      - `AttestedDeviceActor object`

        An attested mobile device authenticated via Apple App Attest.

        - `type: optional "attested_device_actor"`

          default: attested_device_actor

        - `external_client_id: string`

        - `kid_hash: string`

        - `ip_address: optional string or null`

        - `user_agent: optional string or null`

    - `claude_artifact_id: string`

      Tagged ID of the artifact the file was exported from.

    - `claude_artifact_send_id: string`

      Tagged ID of this send; a new one for every link created, so two sends of the same artifact to the same partner are distinct.

    - `claude_artifact_version_id: string`

      The version of the artifact served to the member when they sent it.

    - `mime_type: string`

      MIME type of the exported file, for example `text/html`.

    - `size_bytes: number`

      Size of the exported file in bytes.

    - `id: optional string`

      Unique identifier for the activity e.g. 'activity_abcd1234'

    - `created_at: optional string`

      When this activity occurred.

      format: date-time

    - `organization_id: optional string or null`

      Organization ID this activity is associated with

    - `organization_uuid: optional string or null`

      Organization UUID where the activity occurred. Null when the activity is not tied to an organization (for example, login and logout events or calls to the Compliance API).

    - `partner_mcp_directory_server_id: optional string or null`

      Tagged ID of the partner's MCP directory listing (the listing's public ID), as reported by the member's Claude app when it sent the file. It is not independently verified, and is absent when the app did not report a valid listing ID.

  - `ClaudeArtifactTypeDefaultUpdated object`

    An organization's default artifact for an artifact type (for example, its default design system) was set or cleared. Neither artifact named is itself modified.

    - `type: optional "claude_artifact_type_default_updated"`

      default: claude_artifact_type_default_updated

    - `action: "cleared" or "set" or "unspecified"`

      Whether the default was set or cleared.

      - `"cleared"`

      - `"set"`

      - `"unspecified"`

    - `actor: APIActor or UserActor or UnauthenticatedUserActor or 9 more`

      - `APIActor object`

        - `type: optional "api_actor"`

          default: api_actor

        - `api_key_id: string`

        - `ip_address: string`

        - `user_agent: string`

      - `UserActor object`

        - `type: optional "user_actor"`

          default: user_actor

        - `email_address: string`

          format: email

        - `ip_address: string`

        - `user_agent: string`

        - `user_id: string`

      - `UnauthenticatedUserActor object`

        - `type: optional "unauthenticated_user_actor"`

          default: unauthenticated_user_actor

        - `ip_address: string`

        - `user_agent: string`

        - `unauthenticated_email_address: optional string or null`

          format: email

      - `AnthropicActor object`

        - `type: optional "anthropic_actor"`

          default: anthropic_actor

        - `email_address: optional string or null`

          format: email

      - `SystemActor object`

        Automated background processing performed by Anthropic systems, acting
        without a user or customer credential.

        - `type: optional "system_actor"`

          default: system_actor

        - `service: optional string or null`

          Name of the automated process that performed the action, when known.

      - `AgentActor object`

        An agent acting under its own identity rather than a user's.

        - `type: optional "agent_actor"`

          default: agent_actor

        - `agent_id: string`

          The agent's ID, such as "cagt_01HX...".

      - `AdminAPIKeyActor object`

        - `type: optional "admin_api_key_actor"`

          default: admin_api_key_actor

        - `admin_api_key_id: string`

        - `ip_address: string`

        - `user_agent: string`

      - `ServiceAccountActor object`

        - `type: optional "service_account_actor"`

          default: service_account_actor

        - `ip_address: string`

        - `service_account_id: string`

        - `user_agent: string`

      - `ScimDirectorySyncActor object`

        - `type: optional "scim_directory_sync_actor"`

          default: scim_directory_sync_actor

        - `directory_id: string`

        - `workos_event_id: string`

        - `idp_connection_type: optional string or null`

      - `FederatedIdentityActor object`

        A federated external workload authenticated via a verified OIDC token.

        Carries the verified issuer, subject, and audience claims from the
        presented JWT.

        - `type: optional "federated_identity_actor"`

          default: federated_identity_actor

        - `issuer: string`

        - `subject: string`

        - `audience: optional array of string`

        - `ip_address: optional string or null`

        - `user_agent: optional string or null`

      - `FederatedActor object`

        An external identity asserted by a trusted provider — a cloud-provider
        gateway or a customer-registered federation issuer — acting without an
        Anthropic-provisioned account or service account.

        - `type: optional "federated_actor"`

          default: federated_actor

        - `provider: Aws or Azure or Gcp or Oidc`

          - `Aws object`

            Asserting party: the AWS account the organization is bound to.

            - `type: optional "aws"`

              default: aws

            - `account_id: string`

            - `signed_principal: string`

              The AWS-signed ARN of the IAM principal that requested the token.

          - `Azure object`

            Asserting party: the Azure subscription the organization is bound to.

            - `type: optional "azure"`

              default: azure

            - `subscription_id: string`

          - `Gcp object`

            Asserting party: the GCP project the organization is bound to.

            - `type: optional "gcp"`

              default: gcp

            - `project_number: string`

          - `Oidc object`

            Asserting party: a customer-registered OIDC federation issuer.

            - `type: optional "oidc"`

              default: oidc

            - `issuer: optional string or null`

              The federation issuer's URL. Null when the presented credential failed verification.

        - `ip_address: optional string or null`

        - `subject: optional string or null`

          The provider's verified identifier for the caller; its form depends on the provider.

        - `user_agent: optional string or null`

      - `AttestedDeviceActor object`

        An attested mobile device authenticated via Apple App Attest.

        - `type: optional "attested_device_actor"`

          default: attested_device_actor

        - `external_client_id: string`

        - `kid_hash: string`

        - `ip_address: optional string or null`

        - `user_agent: optional string or null`

    - `claude_artifact_id: string`

      Tagged ID of the artifact that was made the default, or of the artifact that was the default until it was cleared.

    - `scope: "org" or "unspecified"`

      Whose default changed.

      - `"org"`

      - `"unspecified"`

    - `type_claude_artifact_id: string`

      Tagged ID of the published artifact that defines the template (for example, the design-system template) whose default changed.

    - `id: optional string`

      Unique identifier for the activity e.g. 'activity_abcd1234'

    - `created_at: optional string`

      When this activity occurred.

      format: date-time

    - `organization_id: optional string or null`

      Organization ID this activity is associated with

    - `organization_uuid: optional string or null`

      Organization UUID where the activity occurred. Null when the activity is not tied to an organization (for example, login and logout events or calls to the Compliance API).

  - `ClaudeArtifactTypePinUpdated object`

    An artifact was pinned or unpinned for an artifact type (for example, a design system was pinned so every member sees it in their picker). Neither artifact named is itself modified, and pinning does not change who can open it.

    - `type: optional "claude_artifact_type_pin_updated"`

      default: claude_artifact_type_pin_updated

    - `action: "pinned" or "unpinned" or "unspecified"`

      Whether the artifact was pinned or unpinned.

      - `"pinned"`

      - `"unpinned"`

      - `"unspecified"`

    - `actor: APIActor or UserActor or UnauthenticatedUserActor or 9 more`

      - `APIActor object`

        - `type: optional "api_actor"`

          default: api_actor

        - `api_key_id: string`

        - `ip_address: string`

        - `user_agent: string`

      - `UserActor object`

        - `type: optional "user_actor"`

          default: user_actor

        - `email_address: string`

          format: email

        - `ip_address: string`

        - `user_agent: string`

        - `user_id: string`

      - `UnauthenticatedUserActor object`

        - `type: optional "unauthenticated_user_actor"`

          default: unauthenticated_user_actor

        - `ip_address: string`

        - `user_agent: string`

        - `unauthenticated_email_address: optional string or null`

          format: email

      - `AnthropicActor object`

        - `type: optional "anthropic_actor"`

          default: anthropic_actor

        - `email_address: optional string or null`

          format: email

      - `SystemActor object`

        Automated background processing performed by Anthropic systems, acting
        without a user or customer credential.

        - `type: optional "system_actor"`

          default: system_actor

        - `service: optional string or null`

          Name of the automated process that performed the action, when known.

      - `AgentActor object`

        An agent acting under its own identity rather than a user's.

        - `type: optional "agent_actor"`

          default: agent_actor

        - `agent_id: string`

          The agent's ID, such as "cagt_01HX...".

      - `AdminAPIKeyActor object`

        - `type: optional "admin_api_key_actor"`

          default: admin_api_key_actor

        - `admin_api_key_id: string`

        - `ip_address: string`

        - `user_agent: string`

      - `ServiceAccountActor object`

        - `type: optional "service_account_actor"`

          default: service_account_actor

        - `ip_address: string`

        - `service_account_id: string`

        - `user_agent: string`

      - `ScimDirectorySyncActor object`

        - `type: optional "scim_directory_sync_actor"`

          default: scim_directory_sync_actor

        - `directory_id: string`

        - `workos_event_id: string`

        - `idp_connection_type: optional string or null`

      - `FederatedIdentityActor object`

        A federated external workload authenticated via a verified OIDC token.

        Carries the verified issuer, subject, and audience claims from the
        presented JWT.

        - `type: optional "federated_identity_actor"`

          default: federated_identity_actor

        - `issuer: string`

        - `subject: string`

        - `audience: optional array of string`

        - `ip_address: optional string or null`

        - `user_agent: optional string or null`

      - `FederatedActor object`

        An external identity asserted by a trusted provider — a cloud-provider
        gateway or a customer-registered federation issuer — acting without an
        Anthropic-provisioned account or service account.

        - `type: optional "federated_actor"`

          default: federated_actor

        - `provider: Aws or Azure or Gcp or Oidc`

          - `Aws object`

            Asserting party: the AWS account the organization is bound to.

            - `type: optional "aws"`

              default: aws

            - `account_id: string`

            - `signed_principal: string`

              The AWS-signed ARN of the IAM principal that requested the token.

          - `Azure object`

            Asserting party: the Azure subscription the organization is bound to.

            - `type: optional "azure"`

              default: azure

            - `subscription_id: string`

          - `Gcp object`

            Asserting party: the GCP project the organization is bound to.

            - `type: optional "gcp"`

              default: gcp

            - `project_number: string`

          - `Oidc object`

            Asserting party: a customer-registered OIDC federation issuer.

            - `type: optional "oidc"`

              default: oidc

            - `issuer: optional string or null`

              The federation issuer's URL. Null when the presented credential failed verification.

        - `ip_address: optional string or null`

        - `subject: optional string or null`

          The provider's verified identifier for the caller; its form depends on the provider.

        - `user_agent: optional string or null`

      - `AttestedDeviceActor object`

        An attested mobile device authenticated via Apple App Attest.

        - `type: optional "attested_device_actor"`

          default: attested_device_actor

        - `external_client_id: string`

        - `kid_hash: string`

        - `ip_address: optional string or null`

        - `user_agent: optional string or null`

    - `claude_artifact_id: string`

      Tagged ID of the artifact that was pinned or unpinned.

    - `type_claude_artifact_id: string`

      Tagged ID of the published artifact that defines the template (for example, the design-system template) the pin belongs to.

    - `id: optional string`

      Unique identifier for the activity e.g. 'activity_abcd1234'

    - `created_at: optional string`

      When this activity occurred.

      format: date-time

    - `organization_id: optional string or null`

      Organization ID this activity is associated with

    - `organization_uuid: optional string or null`

      Organization UUID where the activity occurred. Null when the activity is not tied to an organization (for example, login and logout events or calls to the Compliance API).

  - `ClaudeChatAccessFailed object`

    A user was denied access to a Claude.ai chat conversation.

    - `type: optional "claude_chat_access_failed"`

      default: claude_chat_access_failed

    - `actor: APIActor or UserActor or UnauthenticatedUserActor or 9 more`

      - `APIActor object`

        - `type: optional "api_actor"`

          default: api_actor

        - `api_key_id: string`

        - `ip_address: string`

        - `user_agent: string`

      - `UserActor object`

        - `type: optional "user_actor"`

          default: user_actor

        - `email_address: string`

          format: email

        - `ip_address: string`

        - `user_agent: string`

        - `user_id: string`

      - `UnauthenticatedUserActor object`

        - `type: optional "unauthenticated_user_actor"`

          default: unauthenticated_user_actor

        - `ip_address: string`

        - `user_agent: string`

        - `unauthenticated_email_address: optional string or null`

          format: email

      - `AnthropicActor object`

        - `type: optional "anthropic_actor"`

          default: anthropic_actor

        - `email_address: optional string or null`

          format: email

      - `SystemActor object`

        Automated background processing performed by Anthropic systems, acting
        without a user or customer credential.

        - `type: optional "system_actor"`

          default: system_actor

        - `service: optional string or null`

          Name of the automated process that performed the action, when known.

      - `AgentActor object`

        An agent acting under its own identity rather than a user's.

        - `type: optional "agent_actor"`

          default: agent_actor

        - `agent_id: string`

          The agent's ID, such as "cagt_01HX...".

      - `AdminAPIKeyActor object`

        - `type: optional "admin_api_key_actor"`

          default: admin_api_key_actor

        - `admin_api_key_id: string`

        - `ip_address: string`

        - `user_agent: string`

      - `ServiceAccountActor object`

        - `type: optional "service_account_actor"`

          default: service_account_actor

        - `ip_address: string`

        - `service_account_id: string`

        - `user_agent: string`

      - `ScimDirectorySyncActor object`

        - `type: optional "scim_directory_sync_actor"`

          default: scim_directory_sync_actor

        - `directory_id: string`

        - `workos_event_id: string`

        - `idp_connection_type: optional string or null`

      - `FederatedIdentityActor object`

        A federated external workload authenticated via a verified OIDC token.

        Carries the verified issuer, subject, and audience claims from the
        presented JWT.

        - `type: optional "federated_identity_actor"`

          default: federated_identity_actor

        - `issuer: string`

        - `subject: string`

        - `audience: optional array of string`

        - `ip_address: optional string or null`

        - `user_agent: optional string or null`

      - `FederatedActor object`

        An external identity asserted by a trusted provider — a cloud-provider
        gateway or a customer-registered federation issuer — acting without an
        Anthropic-provisioned account or service account.

        - `type: optional "federated_actor"`

          default: federated_actor

        - `provider: Aws or Azure or Gcp or Oidc`

          - `Aws object`

            Asserting party: the AWS account the organization is bound to.

            - `type: optional "aws"`

              default: aws

            - `account_id: string`

            - `signed_principal: string`

              The AWS-signed ARN of the IAM principal that requested the token.

          - `Azure object`

            Asserting party: the Azure subscription the organization is bound to.

            - `type: optional "azure"`

              default: azure

            - `subscription_id: string`

          - `Gcp object`

            Asserting party: the GCP project the organization is bound to.

            - `type: optional "gcp"`

              default: gcp

            - `project_number: string`

          - `Oidc object`

            Asserting party: a customer-registered OIDC federation issuer.

            - `type: optional "oidc"`

              default: oidc

            - `issuer: optional string or null`

              The federation issuer's URL. Null when the presented credential failed verification.

        - `ip_address: optional string or null`

        - `subject: optional string or null`

          The provider's verified identifier for the caller; its form depends on the provider.

        - `user_agent: optional string or null`

      - `AttestedDeviceActor object`

        An attested mobile device authenticated via Apple App Attest.

        - `type: optional "attested_device_actor"`

          default: attested_device_actor

        - `external_client_id: string`

        - `kid_hash: string`

        - `ip_address: optional string or null`

        - `user_agent: optional string or null`

    - `claude_chat_id: string`

      The chat conversation the user was denied access to, e.g. "claude_chat_01Ab...".

    - `id: optional string`

      Unique identifier for the activity e.g. 'activity_abcd1234'

    - `created_at: optional string`

      When this activity occurred.

      format: date-time

    - `organization_id: optional string or null`

      Organization ID this activity is associated with

    - `organization_uuid: optional string or null`

      Organization UUID where the activity occurred. Null when the activity is not tied to an organization (for example, login and logout events or calls to the Compliance API).

  - `ClaudeChatCreated object`

    User created a chat.

    - `type: optional "claude_chat_created"`

      default: claude_chat_created

    - `actor: APIActor or UserActor or UnauthenticatedUserActor or 9 more`

      - `APIActor object`

        - `type: optional "api_actor"`

          default: api_actor

        - `api_key_id: string`

        - `ip_address: string`

        - `user_agent: string`

      - `UserActor object`

        - `type: optional "user_actor"`

          default: user_actor

        - `email_address: string`

          format: email

        - `ip_address: string`

        - `user_agent: string`

        - `user_id: string`

      - `UnauthenticatedUserActor object`

        - `type: optional "unauthenticated_user_actor"`

          default: unauthenticated_user_actor

        - `ip_address: string`

        - `user_agent: string`

        - `unauthenticated_email_address: optional string or null`

          format: email

      - `AnthropicActor object`

        - `type: optional "anthropic_actor"`

          default: anthropic_actor

        - `email_address: optional string or null`

          format: email

      - `SystemActor object`

        Automated background processing performed by Anthropic systems, acting
        without a user or customer credential.

        - `type: optional "system_actor"`

          default: system_actor

        - `service: optional string or null`

          Name of the automated process that performed the action, when known.

      - `AgentActor object`

        An agent acting under its own identity rather than a user's.

        - `type: optional "agent_actor"`

          default: agent_actor

        - `agent_id: string`

          The agent's ID, such as "cagt_01HX...".

      - `AdminAPIKeyActor object`

        - `type: optional "admin_api_key_actor"`

          default: admin_api_key_actor

        - `admin_api_key_id: string`

        - `ip_address: string`

        - `user_agent: string`

      - `ServiceAccountActor object`

        - `type: optional "service_account_actor"`

          default: service_account_actor

        - `ip_address: string`

        - `service_account_id: string`

        - `user_agent: string`

      - `ScimDirectorySyncActor object`

        - `type: optional "scim_directory_sync_actor"`

          default: scim_directory_sync_actor

        - `directory_id: string`

        - `workos_event_id: string`

        - `idp_connection_type: optional string or null`

      - `FederatedIdentityActor object`

        A federated external workload authenticated via a verified OIDC token.

        Carries the verified issuer, subject, and audience claims from the
        presented JWT.

        - `type: optional "federated_identity_actor"`

          default: federated_identity_actor

        - `issuer: string`

        - `subject: string`

        - `audience: optional array of string`

        - `ip_address: optional string or null`

        - `user_agent: optional string or null`

      - `FederatedActor object`

        An external identity asserted by a trusted provider — a cloud-provider
        gateway or a customer-registered federation issuer — acting without an
        Anthropic-provisioned account or service account.

        - `type: optional "federated_actor"`

          default: federated_actor

        - `provider: Aws or Azure or Gcp or Oidc`

          - `Aws object`

            Asserting party: the AWS account the organization is bound to.

            - `type: optional "aws"`

              default: aws

            - `account_id: string`

            - `signed_principal: string`

              The AWS-signed ARN of the IAM principal that requested the token.

          - `Azure object`

            Asserting party: the Azure subscription the organization is bound to.

            - `type: optional "azure"`

              default: azure

            - `subscription_id: string`

          - `Gcp object`

            Asserting party: the GCP project the organization is bound to.

            - `type: optional "gcp"`

              default: gcp

            - `project_number: string`

          - `Oidc object`

            Asserting party: a customer-registered OIDC federation issuer.

            - `type: optional "oidc"`

              default: oidc

            - `issuer: optional string or null`

              The federation issuer's URL. Null when the presented credential failed verification.

        - `ip_address: optional string or null`

        - `subject: optional string or null`

          The provider's verified identifier for the caller; its form depends on the provider.

        - `user_agent: optional string or null`

      - `AttestedDeviceActor object`

        An attested mobile device authenticated via Apple App Attest.

        - `type: optional "attested_device_actor"`

          default: attested_device_actor

        - `external_client_id: string`

        - `kid_hash: string`

        - `ip_address: optional string or null`

        - `user_agent: optional string or null`

    - `claude_chat_id: string`

      Tagged ID of the created conversation, e.g. "claude_chat_01HX...".

    - `id: optional string`

      Unique identifier for the activity e.g. 'activity_abcd1234'

    - `claude_project_id: optional string or null`

      Tagged ID of the project the chat was created in, if any, e.g. "claude_proj_01HX...".

    - `created_at: optional string`

      When this activity occurred.

      format: date-time

    - `organization_id: optional string or null`

      Organization ID this activity is associated with

    - `organization_uuid: optional string or null`

      Organization UUID where the activity occurred. Null when the activity is not tied to an organization (for example, login and logout events or calls to the Compliance API).

  - `ClaudeChatDeleted object`

    A Claude.ai chat conversation was deleted.

    - `type: optional "claude_chat_deleted"`

      default: claude_chat_deleted

    - `actor: APIActor or UserActor or UnauthenticatedUserActor or 9 more`

      - `APIActor object`

        - `type: optional "api_actor"`

          default: api_actor

        - `api_key_id: string`

        - `ip_address: string`

        - `user_agent: string`

      - `UserActor object`

        - `type: optional "user_actor"`

          default: user_actor

        - `email_address: string`

          format: email

        - `ip_address: string`

        - `user_agent: string`

        - `user_id: string`

      - `UnauthenticatedUserActor object`

        - `type: optional "unauthenticated_user_actor"`

          default: unauthenticated_user_actor

        - `ip_address: string`

        - `user_agent: string`

        - `unauthenticated_email_address: optional string or null`

          format: email

      - `AnthropicActor object`

        - `type: optional "anthropic_actor"`

          default: anthropic_actor

        - `email_address: optional string or null`

          format: email

      - `SystemActor object`

        Automated background processing performed by Anthropic systems, acting
        without a user or customer credential.

        - `type: optional "system_actor"`

          default: system_actor

        - `service: optional string or null`

          Name of the automated process that performed the action, when known.

      - `AgentActor object`

        An agent acting under its own identity rather than a user's.

        - `type: optional "agent_actor"`

          default: agent_actor

        - `agent_id: string`

          The agent's ID, such as "cagt_01HX...".

      - `AdminAPIKeyActor object`

        - `type: optional "admin_api_key_actor"`

          default: admin_api_key_actor

        - `admin_api_key_id: string`

        - `ip_address: string`

        - `user_agent: string`

      - `ServiceAccountActor object`

        - `type: optional "service_account_actor"`

          default: service_account_actor

        - `ip_address: string`

        - `service_account_id: string`

        - `user_agent: string`

      - `ScimDirectorySyncActor object`

        - `type: optional "scim_directory_sync_actor"`

          default: scim_directory_sync_actor

        - `directory_id: string`

        - `workos_event_id: string`

        - `idp_connection_type: optional string or null`

      - `FederatedIdentityActor object`

        A federated external workload authenticated via a verified OIDC token.

        Carries the verified issuer, subject, and audience claims from the
        presented JWT.

        - `type: optional "federated_identity_actor"`

          default: federated_identity_actor

        - `issuer: string`

        - `subject: string`

        - `audience: optional array of string`

        - `ip_address: optional string or null`

        - `user_agent: optional string or null`

      - `FederatedActor object`

        An external identity asserted by a trusted provider — a cloud-provider
        gateway or a customer-registered federation issuer — acting without an
        Anthropic-provisioned account or service account.

        - `type: optional "federated_actor"`

          default: federated_actor

        - `provider: Aws or Azure or Gcp or Oidc`

          - `Aws object`

            Asserting party: the AWS account the organization is bound to.

            - `type: optional "aws"`

              default: aws

            - `account_id: string`

            - `signed_principal: string`

              The AWS-signed ARN of the IAM principal that requested the token.

          - `Azure object`

            Asserting party: the Azure subscription the organization is bound to.

            - `type: optional "azure"`

              default: azure

            - `subscription_id: string`

          - `Gcp object`

            Asserting party: the GCP project the organization is bound to.

            - `type: optional "gcp"`

              default: gcp

            - `project_number: string`

          - `Oidc object`

            Asserting party: a customer-registered OIDC federation issuer.

            - `type: optional "oidc"`

              default: oidc

            - `issuer: optional string or null`

              The federation issuer's URL. Null when the presented credential failed verification.

        - `ip_address: optional string or null`

        - `subject: optional string or null`

          The provider's verified identifier for the caller; its form depends on the provider.

        - `user_agent: optional string or null`

      - `AttestedDeviceActor object`

        An attested mobile device authenticated via Apple App Attest.

        - `type: optional "attested_device_actor"`

          default: attested_device_actor

        - `external_client_id: string`

        - `kid_hash: string`

        - `ip_address: optional string or null`

        - `user_agent: optional string or null`

    - `claude_chat_id: string`

      The chat conversation that was deleted, e.g. "claude_chat_01HX...".

    - `id: optional string`

      Unique identifier for the activity e.g. 'activity_abcd1234'

    - `claude_project_id: optional string or null`

      The project the chat belonged to, if any, e.g. "claude_proj_01HX...".

    - `created_at: optional string`

      When this activity occurred.

      format: date-time

    - `organization_id: optional string or null`

      Organization ID this activity is associated with

    - `organization_uuid: optional string or null`

      Organization UUID where the activity occurred. Null when the activity is not tied to an organization (for example, login and logout events or calls to the Compliance API).

  - `ClaudeChatDeletionFailed object`

    A request to delete a Claude.ai chat conversation failed.

    - `type: optional "claude_chat_deletion_failed"`

      default: claude_chat_deletion_failed

    - `actor: APIActor or UserActor or UnauthenticatedUserActor or 9 more`

      - `APIActor object`

        - `type: optional "api_actor"`

          default: api_actor

        - `api_key_id: string`

        - `ip_address: string`

        - `user_agent: string`

      - `UserActor object`

        - `type: optional "user_actor"`

          default: user_actor

        - `email_address: string`

          format: email

        - `ip_address: string`

        - `user_agent: string`

        - `user_id: string`

      - `UnauthenticatedUserActor object`

        - `type: optional "unauthenticated_user_actor"`

          default: unauthenticated_user_actor

        - `ip_address: string`

        - `user_agent: string`

        - `unauthenticated_email_address: optional string or null`

          format: email

      - `AnthropicActor object`

        - `type: optional "anthropic_actor"`

          default: anthropic_actor

        - `email_address: optional string or null`

          format: email

      - `SystemActor object`

        Automated background processing performed by Anthropic systems, acting
        without a user or customer credential.

        - `type: optional "system_actor"`

          default: system_actor

        - `service: optional string or null`

          Name of the automated process that performed the action, when known.

      - `AgentActor object`

        An agent acting under its own identity rather than a user's.

        - `type: optional "agent_actor"`

          default: agent_actor

        - `agent_id: string`

          The agent's ID, such as "cagt_01HX...".

      - `AdminAPIKeyActor object`

        - `type: optional "admin_api_key_actor"`

          default: admin_api_key_actor

        - `admin_api_key_id: string`

        - `ip_address: string`

        - `user_agent: string`

      - `ServiceAccountActor object`

        - `type: optional "service_account_actor"`

          default: service_account_actor

        - `ip_address: string`

        - `service_account_id: string`

        - `user_agent: string`

      - `ScimDirectorySyncActor object`

        - `type: optional "scim_directory_sync_actor"`

          default: scim_directory_sync_actor

        - `directory_id: string`

        - `workos_event_id: string`

        - `idp_connection_type: optional string or null`

      - `FederatedIdentityActor object`

        A federated external workload authenticated via a verified OIDC token.

        Carries the verified issuer, subject, and audience claims from the
        presented JWT.

        - `type: optional "federated_identity_actor"`

          default: federated_identity_actor

        - `issuer: string`

        - `subject: string`

        - `audience: optional array of string`

        - `ip_address: optional string or null`

        - `user_agent: optional string or null`

      - `FederatedActor object`

        An external identity asserted by a trusted provider — a cloud-provider
        gateway or a customer-registered federation issuer — acting without an
        Anthropic-provisioned account or service account.

        - `type: optional "federated_actor"`

          default: federated_actor

        - `provider: Aws or Azure or Gcp or Oidc`

          - `Aws object`

            Asserting party: the AWS account the organization is bound to.

            - `type: optional "aws"`

              default: aws

            - `account_id: string`

            - `signed_principal: string`

              The AWS-signed ARN of the IAM principal that requested the token.

          - `Azure object`

            Asserting party: the Azure subscription the organization is bound to.

            - `type: optional "azure"`

              default: azure

            - `subscription_id: string`

          - `Gcp object`

            Asserting party: the GCP project the organization is bound to.

            - `type: optional "gcp"`

              default: gcp

            - `project_number: string`

          - `Oidc object`

            Asserting party: a customer-registered OIDC federation issuer.

            - `type: optional "oidc"`

              default: oidc

            - `issuer: optional string or null`

              The federation issuer's URL. Null when the presented credential failed verification.

        - `ip_address: optional string or null`

        - `subject: optional string or null`

          The provider's verified identifier for the caller; its form depends on the provider.

        - `user_agent: optional string or null`

      - `AttestedDeviceActor object`

        An attested mobile device authenticated via Apple App Attest.

        - `type: optional "attested_device_actor"`

          default: attested_device_actor

        - `external_client_id: string`

        - `kid_hash: string`

        - `ip_address: optional string or null`

        - `user_agent: optional string or null`

    - `claude_chat_id: string`

      The chat conversation the deletion targeted, e.g. "claude_chat_01HX...".

    - `id: optional string`

      Unique identifier for the activity e.g. 'activity_abcd1234'

    - `created_at: optional string`

      When this activity occurred.

      format: date-time

    - `organization_id: optional string or null`

      Organization ID this activity is associated with

    - `organization_uuid: optional string or null`

      Organization UUID where the activity occurred. Null when the activity is not tied to an organization (for example, login and logout events or calls to the Compliance API).

  - `ClaudeChatSyncSourceCreated object`

    A sync source was connected for syncing external content into Claude chats.

    - `type: optional "claude_chat_sync_source_created"`

      default: claude_chat_sync_source_created

    - `actor: APIActor or UserActor or UnauthenticatedUserActor or 9 more`

      - `APIActor object`

        - `type: optional "api_actor"`

          default: api_actor

        - `api_key_id: string`

        - `ip_address: string`

        - `user_agent: string`

      - `UserActor object`

        - `type: optional "user_actor"`

          default: user_actor

        - `email_address: string`

          format: email

        - `ip_address: string`

        - `user_agent: string`

        - `user_id: string`

      - `UnauthenticatedUserActor object`

        - `type: optional "unauthenticated_user_actor"`

          default: unauthenticated_user_actor

        - `ip_address: string`

        - `user_agent: string`

        - `unauthenticated_email_address: optional string or null`

          format: email

      - `AnthropicActor object`

        - `type: optional "anthropic_actor"`

          default: anthropic_actor

        - `email_address: optional string or null`

          format: email

      - `SystemActor object`

        Automated background processing performed by Anthropic systems, acting
        without a user or customer credential.

        - `type: optional "system_actor"`

          default: system_actor

        - `service: optional string or null`

          Name of the automated process that performed the action, when known.

      - `AgentActor object`

        An agent acting under its own identity rather than a user's.

        - `type: optional "agent_actor"`

          default: agent_actor

        - `agent_id: string`

          The agent's ID, such as "cagt_01HX...".

      - `AdminAPIKeyActor object`

        - `type: optional "admin_api_key_actor"`

          default: admin_api_key_actor

        - `admin_api_key_id: string`

        - `ip_address: string`

        - `user_agent: string`

      - `ServiceAccountActor object`

        - `type: optional "service_account_actor"`

          default: service_account_actor

        - `ip_address: string`

        - `service_account_id: string`

        - `user_agent: string`

      - `ScimDirectorySyncActor object`

        - `type: optional "scim_directory_sync_actor"`

          default: scim_directory_sync_actor

        - `directory_id: string`

        - `workos_event_id: string`

        - `idp_connection_type: optional string or null`

      - `FederatedIdentityActor object`

        A federated external workload authenticated via a verified OIDC token.

        Carries the verified issuer, subject, and audience claims from the
        presented JWT.

        - `type: optional "federated_identity_actor"`

          default: federated_identity_actor

        - `issuer: string`

        - `subject: string`

        - `audience: optional array of string`

        - `ip_address: optional string or null`

        - `user_agent: optional string or null`

      - `FederatedActor object`

        An external identity asserted by a trusted provider — a cloud-provider
        gateway or a customer-registered federation issuer — acting without an
        Anthropic-provisioned account or service account.

        - `type: optional "federated_actor"`

          default: federated_actor

        - `provider: Aws or Azure or Gcp or Oidc`

          - `Aws object`

            Asserting party: the AWS account the organization is bound to.

            - `type: optional "aws"`

              default: aws

            - `account_id: string`

            - `signed_principal: string`

              The AWS-signed ARN of the IAM principal that requested the token.

          - `Azure object`

            Asserting party: the Azure subscription the organization is bound to.

            - `type: optional "azure"`

              default: azure

            - `subscription_id: string`

          - `Gcp object`

            Asserting party: the GCP project the organization is bound to.

            - `type: optional "gcp"`

              default: gcp

            - `project_number: string`

          - `Oidc object`

            Asserting party: a customer-registered OIDC federation issuer.

            - `type: optional "oidc"`

              default: oidc

            - `issuer: optional string or null`

              The federation issuer's URL. Null when the presented credential failed verification.

        - `ip_address: optional string or null`

        - `subject: optional string or null`

          The provider's verified identifier for the caller; its form depends on the provider.

        - `user_agent: optional string or null`

      - `AttestedDeviceActor object`

        An attested mobile device authenticated via Apple App Attest.

        - `type: optional "attested_device_actor"`

          default: attested_device_actor

        - `external_client_id: string`

        - `kid_hash: string`

        - `ip_address: optional string or null`

        - `user_agent: optional string or null`

    - `claude_chat_sync_source_id: string`

      Tagged ID of the chat-scoped sync source that was created.

    - `provider: string`

      The external provider backing the sync source, e.g. `github`, `google_drive`, `outline`, `slack`, `salesforce`, `google_calendar`, `gmail`, `asana`, or `mcp_resources`.

    - `id: optional string`

      Unique identifier for the activity e.g. 'activity_abcd1234'

    - `created_at: optional string`

      When this activity occurred.

      format: date-time

    - `organization_id: optional string or null`

      Organization ID this activity is associated with

    - `organization_uuid: optional string or null`

      Organization UUID where the activity occurred. Null when the activity is not tied to an organization (for example, login and logout events or calls to the Compliance API).

    - `resource_descriptor: optional string or null`

      A short provider-specific identifier for the external resource that was connected, e.g. `owner/repo` for GitHub or a file ID for Google Drive.

  - `ClaudeChatSyncSourceDeleted object`

    A sync source was disconnected from Claude chats.

    - `type: optional "claude_chat_sync_source_deleted"`

      default: claude_chat_sync_source_deleted

    - `actor: APIActor or UserActor or UnauthenticatedUserActor or 9 more`

      - `APIActor object`

        - `type: optional "api_actor"`

          default: api_actor

        - `api_key_id: string`

        - `ip_address: string`

        - `user_agent: string`

      - `UserActor object`

        - `type: optional "user_actor"`

          default: user_actor

        - `email_address: string`

          format: email

        - `ip_address: string`

        - `user_agent: string`

        - `user_id: string`

      - `UnauthenticatedUserActor object`

        - `type: optional "unauthenticated_user_actor"`

          default: unauthenticated_user_actor

        - `ip_address: string`

        - `user_agent: string`

        - `unauthenticated_email_address: optional string or null`

          format: email

      - `AnthropicActor object`

        - `type: optional "anthropic_actor"`

          default: anthropic_actor

        - `email_address: optional string or null`

          format: email

      - `SystemActor object`

        Automated background processing performed by Anthropic systems, acting
        without a user or customer credential.

        - `type: optional "system_actor"`

          default: system_actor

        - `service: optional string or null`

          Name of the automated process that performed the action, when known.

      - `AgentActor object`

        An agent acting under its own identity rather than a user's.

        - `type: optional "agent_actor"`

          default: agent_actor

        - `agent_id: string`

          The agent's ID, such as "cagt_01HX...".

      - `AdminAPIKeyActor object`

        - `type: optional "admin_api_key_actor"`

          default: admin_api_key_actor

        - `admin_api_key_id: string`

        - `ip_address: string`

        - `user_agent: string`

      - `ServiceAccountActor object`

        - `type: optional "service_account_actor"`

          default: service_account_actor

        - `ip_address: string`

        - `service_account_id: string`

        - `user_agent: string`

      - `ScimDirectorySyncActor object`

        - `type: optional "scim_directory_sync_actor"`

          default: scim_directory_sync_actor

        - `directory_id: string`

        - `workos_event_id: string`

        - `idp_connection_type: optional string or null`

      - `FederatedIdentityActor object`

        A federated external workload authenticated via a verified OIDC token.

        Carries the verified issuer, subject, and audience claims from the
        presented JWT.

        - `type: optional "federated_identity_actor"`

          default: federated_identity_actor

        - `issuer: string`

        - `subject: string`

        - `audience: optional array of string`

        - `ip_address: optional string or null`

        - `user_agent: optional string or null`

      - `FederatedActor object`

        An external identity asserted by a trusted provider — a cloud-provider
        gateway or a customer-registered federation issuer — acting without an
        Anthropic-provisioned account or service account.

        - `type: optional "federated_actor"`

          default: federated_actor

        - `provider: Aws or Azure or Gcp or Oidc`

          - `Aws object`

            Asserting party: the AWS account the organization is bound to.

            - `type: optional "aws"`

              default: aws

            - `account_id: string`

            - `signed_principal: string`

              The AWS-signed ARN of the IAM principal that requested the token.

          - `Azure object`

            Asserting party: the Azure subscription the organization is bound to.

            - `type: optional "azure"`

              default: azure

            - `subscription_id: string`

          - `Gcp object`

            Asserting party: the GCP project the organization is bound to.

            - `type: optional "gcp"`

              default: gcp

            - `project_number: string`

          - `Oidc object`

            Asserting party: a customer-registered OIDC federation issuer.

            - `type: optional "oidc"`

              default: oidc

            - `issuer: optional string or null`

              The federation issuer's URL. Null when the presented credential failed verification.

        - `ip_address: optional string or null`

        - `subject: optional string or null`

          The provider's verified identifier for the caller; its form depends on the provider.

        - `user_agent: optional string or null`

      - `AttestedDeviceActor object`

        An attested mobile device authenticated via Apple App Attest.

        - `type: optional "attested_device_actor"`

          default: attested_device_actor

        - `external_client_id: string`

        - `kid_hash: string`

        - `ip_address: optional string or null`

        - `user_agent: optional string or null`

    - `claude_chat_sync_source_id: string`

      Tagged ID of the chat-scoped sync source that was deleted.

    - `provider: string`

      The external provider backing the sync source. Always `unspecified` for deletion events.

    - `id: optional string`

      Unique identifier for the activity e.g. 'activity_abcd1234'

    - `created_at: optional string`

      When this activity occurred.

      format: date-time

    - `organization_id: optional string or null`

      Organization ID this activity is associated with

    - `organization_uuid: optional string or null`

      Organization UUID where the activity occurred. Null when the activity is not tied to an organization (for example, login and logout events or calls to the Compliance API).

  - `ClaudeChatSyncSourceUpdated object`

    A Claude chat sync source's configuration was updated.

    - `type: optional "claude_chat_sync_source_updated"`

      default: claude_chat_sync_source_updated

    - `actor: APIActor or UserActor or UnauthenticatedUserActor or 9 more`

      - `APIActor object`

        - `type: optional "api_actor"`

          default: api_actor

        - `api_key_id: string`

        - `ip_address: string`

        - `user_agent: string`

      - `UserActor object`

        - `type: optional "user_actor"`

          default: user_actor

        - `email_address: string`

          format: email

        - `ip_address: string`

        - `user_agent: string`

        - `user_id: string`

      - `UnauthenticatedUserActor object`

        - `type: optional "unauthenticated_user_actor"`

          default: unauthenticated_user_actor

        - `ip_address: string`

        - `user_agent: string`

        - `unauthenticated_email_address: optional string or null`

          format: email

      - `AnthropicActor object`

        - `type: optional "anthropic_actor"`

          default: anthropic_actor

        - `email_address: optional string or null`

          format: email

      - `SystemActor object`

        Automated background processing performed by Anthropic systems, acting
        without a user or customer credential.

        - `type: optional "system_actor"`

          default: system_actor

        - `service: optional string or null`

          Name of the automated process that performed the action, when known.

      - `AgentActor object`

        An agent acting under its own identity rather than a user's.

        - `type: optional "agent_actor"`

          default: agent_actor

        - `agent_id: string`

          The agent's ID, such as "cagt_01HX...".

      - `AdminAPIKeyActor object`

        - `type: optional "admin_api_key_actor"`

          default: admin_api_key_actor

        - `admin_api_key_id: string`

        - `ip_address: string`

        - `user_agent: string`

      - `ServiceAccountActor object`

        - `type: optional "service_account_actor"`

          default: service_account_actor

        - `ip_address: string`

        - `service_account_id: string`

        - `user_agent: string`

      - `ScimDirectorySyncActor object`

        - `type: optional "scim_directory_sync_actor"`

          default: scim_directory_sync_actor

        - `directory_id: string`

        - `workos_event_id: string`

        - `idp_connection_type: optional string or null`

      - `FederatedIdentityActor object`

        A federated external workload authenticated via a verified OIDC token.

        Carries the verified issuer, subject, and audience claims from the
        presented JWT.

        - `type: optional "federated_identity_actor"`

          default: federated_identity_actor

        - `issuer: string`

        - `subject: string`

        - `audience: optional array of string`

        - `ip_address: optional string or null`

        - `user_agent: optional string or null`

      - `FederatedActor object`

        An external identity asserted by a trusted provider — a cloud-provider
        gateway or a customer-registered federation issuer — acting without an
        Anthropic-provisioned account or service account.

        - `type: optional "federated_actor"`

          default: federated_actor

        - `provider: Aws or Azure or Gcp or Oidc`

          - `Aws object`

            Asserting party: the AWS account the organization is bound to.

            - `type: optional "aws"`

              default: aws

            - `account_id: string`

            - `signed_principal: string`

              The AWS-signed ARN of the IAM principal that requested the token.

          - `Azure object`

            Asserting party: the Azure subscription the organization is bound to.

            - `type: optional "azure"`

              default: azure

            - `subscription_id: string`

          - `Gcp object`

            Asserting party: the GCP project the organization is bound to.

            - `type: optional "gcp"`

              default: gcp

            - `project_number: string`

          - `Oidc object`

            Asserting party: a customer-registered OIDC federation issuer.

            - `type: optional "oidc"`

              default: oidc

            - `issuer: optional string or null`

              The federation issuer's URL. Null when the presented credential failed verification.

        - `ip_address: optional string or null`

        - `subject: optional string or null`

          The provider's verified identifier for the caller; its form depends on the provider.

        - `user_agent: optional string or null`

      - `AttestedDeviceActor object`

        An attested mobile device authenticated via Apple App Attest.

        - `type: optional "attested_device_actor"`

          default: attested_device_actor

        - `external_client_id: string`

        - `kid_hash: string`

        - `ip_address: optional string or null`

        - `user_agent: optional string or null`

    - `claude_chat_sync_source_id: string`

      Tagged ID of the chat-scoped sync source that was updated.

    - `provider: string`

      The external provider backing the sync source, e.g. `github`, `google_drive`, `outline`, `slack`, `salesforce`, `google_calendar`, `gmail`, `asana`, or `mcp_resources`.

    - `id: optional string`

      Unique identifier for the activity e.g. 'activity_abcd1234'

    - `config_changed: optional boolean or null`

      Whether the update changed the stored sync-source configuration, including sync settings such as path filters. False for a re-sync or a metadata-only refresh of the same resource.

    - `created_at: optional string`

      When this activity occurred.

      format: date-time

    - `organization_id: optional string or null`

      Organization ID this activity is associated with

    - `organization_uuid: optional string or null`

      Organization UUID where the activity occurred. Null when the activity is not tied to an organization (for example, login and logout events or calls to the Compliance API).

    - `resource_descriptor: optional string or null`

      A short provider-specific identifier for the external resource after the update, e.g. `owner/repo` for GitHub or a file ID for Google Drive.

  - `ClaudeChatTagsUpdated object`

    The tags on a chat were changed: a value was set or changed for some tag keys, or removed for others.

    - `type: optional "claude_chat_tags_updated"`

      default: claude_chat_tags_updated

    - `actor: APIActor or UserActor or UnauthenticatedUserActor or 9 more`

      - `APIActor object`

        - `type: optional "api_actor"`

          default: api_actor

        - `api_key_id: string`

        - `ip_address: string`

        - `user_agent: string`

      - `UserActor object`

        - `type: optional "user_actor"`

          default: user_actor

        - `email_address: string`

          format: email

        - `ip_address: string`

        - `user_agent: string`

        - `user_id: string`

      - `UnauthenticatedUserActor object`

        - `type: optional "unauthenticated_user_actor"`

          default: unauthenticated_user_actor

        - `ip_address: string`

        - `user_agent: string`

        - `unauthenticated_email_address: optional string or null`

          format: email

      - `AnthropicActor object`

        - `type: optional "anthropic_actor"`

          default: anthropic_actor

        - `email_address: optional string or null`

          format: email

      - `SystemActor object`

        Automated background processing performed by Anthropic systems, acting
        without a user or customer credential.

        - `type: optional "system_actor"`

          default: system_actor

        - `service: optional string or null`

          Name of the automated process that performed the action, when known.

      - `AgentActor object`

        An agent acting under its own identity rather than a user's.

        - `type: optional "agent_actor"`

          default: agent_actor

        - `agent_id: string`

          The agent's ID, such as "cagt_01HX...".

      - `AdminAPIKeyActor object`

        - `type: optional "admin_api_key_actor"`

          default: admin_api_key_actor

        - `admin_api_key_id: string`

        - `ip_address: string`

        - `user_agent: string`

      - `ServiceAccountActor object`

        - `type: optional "service_account_actor"`

          default: service_account_actor

        - `ip_address: string`

        - `service_account_id: string`

        - `user_agent: string`

      - `ScimDirectorySyncActor object`

        - `type: optional "scim_directory_sync_actor"`

          default: scim_directory_sync_actor

        - `directory_id: string`

        - `workos_event_id: string`

        - `idp_connection_type: optional string or null`

      - `FederatedIdentityActor object`

        A federated external workload authenticated via a verified OIDC token.

        Carries the verified issuer, subject, and audience claims from the
        presented JWT.

        - `type: optional "federated_identity_actor"`

          default: federated_identity_actor

        - `issuer: string`

        - `subject: string`

        - `audience: optional array of string`

        - `ip_address: optional string or null`

        - `user_agent: optional string or null`

      - `FederatedActor object`

        An external identity asserted by a trusted provider — a cloud-provider
        gateway or a customer-registered federation issuer — acting without an
        Anthropic-provisioned account or service account.

        - `type: optional "federated_actor"`

          default: federated_actor

        - `provider: Aws or Azure or Gcp or Oidc`

          - `Aws object`

            Asserting party: the AWS account the organization is bound to.

            - `type: optional "aws"`

              default: aws

            - `account_id: string`

            - `signed_principal: string`

              The AWS-signed ARN of the IAM principal that requested the token.

          - `Azure object`

            Asserting party: the Azure subscription the organization is bound to.

            - `type: optional "azure"`

              default: azure

            - `subscription_id: string`

          - `Gcp object`

            Asserting party: the GCP project the organization is bound to.

            - `type: optional "gcp"`

              default: gcp

            - `project_number: string`

          - `Oidc object`

            Asserting party: a customer-registered OIDC federation issuer.

            - `type: optional "oidc"`

              default: oidc

            - `issuer: optional string or null`

              The federation issuer's URL. Null when the presented credential failed verification.

        - `ip_address: optional string or null`

        - `subject: optional string or null`

          The provider's verified identifier for the caller; its form depends on the provider.

        - `user_agent: optional string or null`

      - `AttestedDeviceActor object`

        An attested mobile device authenticated via Apple App Attest.

        - `type: optional "attested_device_actor"`

          default: attested_device_actor

        - `external_client_id: string`

        - `kid_hash: string`

        - `ip_address: optional string or null`

        - `user_agent: optional string or null`

    - `claude_chat_id: string`

      Tagged ID of the chat, e.g. "claude_chat_01HX...".

    - `id: optional string`

      Unique identifier for the activity e.g. 'activity_abcd1234'

    - `created_at: optional string`

      When this activity occurred.

      format: date-time

    - `organization_id: optional string or null`

      Organization ID this activity is associated with

    - `organization_uuid: optional string or null`

      Organization UUID where the activity occurred. Null when the activity is not tied to an organization (for example, login and logout events or calls to the Compliance API).

    - `removed_claude_project_tag_key_ids: optional array of string`

      Tagged IDs of the tag keys whose value was removed from the chat.

    - `set_claude_project_tag_key_ids: optional array of string`

      Tagged IDs of the tag keys whose value on the chat was set or changed.

  - `ClaudeChatUpdated object`

    A chat's metadata, such as its name or model, was updated.

    - `type: optional "claude_chat_updated"`

      default: claude_chat_updated

    - `actor: APIActor or UserActor or UnauthenticatedUserActor or 9 more`

      - `APIActor object`

        - `type: optional "api_actor"`

          default: api_actor

        - `api_key_id: string`

        - `ip_address: string`

        - `user_agent: string`

      - `UserActor object`

        - `type: optional "user_actor"`

          default: user_actor

        - `email_address: string`

          format: email

        - `ip_address: string`

        - `user_agent: string`

        - `user_id: string`

      - `UnauthenticatedUserActor object`

        - `type: optional "unauthenticated_user_actor"`

          default: unauthenticated_user_actor

        - `ip_address: string`

        - `user_agent: string`

        - `unauthenticated_email_address: optional string or null`

          format: email

      - `AnthropicActor object`

        - `type: optional "anthropic_actor"`

          default: anthropic_actor

        - `email_address: optional string or null`

          format: email

      - `SystemActor object`

        Automated background processing performed by Anthropic systems, acting
        without a user or customer credential.

        - `type: optional "system_actor"`

          default: system_actor

        - `service: optional string or null`

          Name of the automated process that performed the action, when known.

      - `AgentActor object`

        An agent acting under its own identity rather than a user's.

        - `type: optional "agent_actor"`

          default: agent_actor

        - `agent_id: string`

          The agent's ID, such as "cagt_01HX...".

      - `AdminAPIKeyActor object`

        - `type: optional "admin_api_key_actor"`

          default: admin_api_key_actor

        - `admin_api_key_id: string`

        - `ip_address: string`

        - `user_agent: string`

      - `ServiceAccountActor object`

        - `type: optional "service_account_actor"`

          default: service_account_actor

        - `ip_address: string`

        - `service_account_id: string`

        - `user_agent: string`

      - `ScimDirectorySyncActor object`

        - `type: optional "scim_directory_sync_actor"`

          default: scim_directory_sync_actor

        - `directory_id: string`

        - `workos_event_id: string`

        - `idp_connection_type: optional string or null`

      - `FederatedIdentityActor object`

        A federated external workload authenticated via a verified OIDC token.

        Carries the verified issuer, subject, and audience claims from the
        presented JWT.

        - `type: optional "federated_identity_actor"`

          default: federated_identity_actor

        - `issuer: string`

        - `subject: string`

        - `audience: optional array of string`

        - `ip_address: optional string or null`

        - `user_agent: optional string or null`

      - `FederatedActor object`

        An external identity asserted by a trusted provider — a cloud-provider
        gateway or a customer-registered federation issuer — acting without an
        Anthropic-provisioned account or service account.

        - `type: optional "federated_actor"`

          default: federated_actor

        - `provider: Aws or Azure or Gcp or Oidc`

          - `Aws object`

            Asserting party: the AWS account the organization is bound to.

            - `type: optional "aws"`

              default: aws

            - `account_id: string`

            - `signed_principal: string`

              The AWS-signed ARN of the IAM principal that requested the token.

          - `Azure object`

            Asserting party: the Azure subscription the organization is bound to.

            - `type: optional "azure"`

              default: azure

            - `subscription_id: string`

          - `Gcp object`

            Asserting party: the GCP project the organization is bound to.

            - `type: optional "gcp"`

              default: gcp

            - `project_number: string`

          - `Oidc object`

            Asserting party: a customer-registered OIDC federation issuer.

            - `type: optional "oidc"`

              default: oidc

            - `issuer: optional string or null`

              The federation issuer's URL. Null when the presented credential failed verification.

        - `ip_address: optional string or null`

        - `subject: optional string or null`

          The provider's verified identifier for the caller; its form depends on the provider.

        - `user_agent: optional string or null`

      - `AttestedDeviceActor object`

        An attested mobile device authenticated via Apple App Attest.

        - `type: optional "attested_device_actor"`

          default: attested_device_actor

        - `external_client_id: string`

        - `kid_hash: string`

        - `ip_address: optional string or null`

        - `user_agent: optional string or null`

    - `claude_chat_id: string`

      Tagged ID of the updated conversation, e.g. "claude_chat_01HX...".

    - `id: optional string`

      Unique identifier for the activity e.g. 'activity_abcd1234'

    - `acted_through: optional "claude_tool" or "unspecified" or null`

      The software known to have made the update on the actor's behalf. `claude_tool`: the chat was renamed through Claude's built-in tool for renaming chats. The actor is then the chat's owner, and the IP address and user agent are placeholders (`0.0.0.0` and `UNKNOWN`). The value does not show whether the owner asked for the new name or approved it. Omitted otherwise; its absence does not show that a person made the update. Values may be added over time.

      - `"claude_tool"`

      - `"unspecified"`

    - `claude_project_id: optional string or null`

      Tagged ID of the project the chat belongs to, if any, e.g. "claude_proj_01HX...".

    - `created_at: optional string`

      When this activity occurred.

      format: date-time

    - `organization_id: optional string or null`

      Organization ID this activity is associated with

    - `organization_uuid: optional string or null`

      Organization UUID where the activity occurred. Null when the activity is not tied to an organization (for example, login and logout events or calls to the Compliance API).

  - `ClaudeChatViewed object`

    A user viewed a Claude.ai chat conversation.

    - `type: optional "claude_chat_viewed"`

      default: claude_chat_viewed

    - `actor: APIActor or UserActor or UnauthenticatedUserActor or 9 more`

      - `APIActor object`

        - `type: optional "api_actor"`

          default: api_actor

        - `api_key_id: string`

        - `ip_address: string`

        - `user_agent: string`

      - `UserActor object`

        - `type: optional "user_actor"`

          default: user_actor

        - `email_address: string`

          format: email

        - `ip_address: string`

        - `user_agent: string`

        - `user_id: string`

      - `UnauthenticatedUserActor object`

        - `type: optional "unauthenticated_user_actor"`

          default: unauthenticated_user_actor

        - `ip_address: string`

        - `user_agent: string`

        - `unauthenticated_email_address: optional string or null`

          format: email

      - `AnthropicActor object`

        - `type: optional "anthropic_actor"`

          default: anthropic_actor

        - `email_address: optional string or null`

          format: email

      - `SystemActor object`

        Automated background processing performed by Anthropic systems, acting
        without a user or customer credential.

        - `type: optional "system_actor"`

          default: system_actor

        - `service: optional string or null`

          Name of the automated process that performed the action, when known.

      - `AgentActor object`

        An agent acting under its own identity rather than a user's.

        - `type: optional "agent_actor"`

          default: agent_actor

        - `agent_id: string`

          The agent's ID, such as "cagt_01HX...".

      - `AdminAPIKeyActor object`

        - `type: optional "admin_api_key_actor"`

          default: admin_api_key_actor

        - `admin_api_key_id: string`

        - `ip_address: string`

        - `user_agent: string`

      - `ServiceAccountActor object`

        - `type: optional "service_account_actor"`

          default: service_account_actor

        - `ip_address: string`

        - `service_account_id: string`

        - `user_agent: string`

      - `ScimDirectorySyncActor object`

        - `type: optional "scim_directory_sync_actor"`

          default: scim_directory_sync_actor

        - `directory_id: string`

        - `workos_event_id: string`

        - `idp_connection_type: optional string or null`

      - `FederatedIdentityActor object`

        A federated external workload authenticated via a verified OIDC token.

        Carries the verified issuer, subject, and audience claims from the
        presented JWT.

        - `type: optional "federated_identity_actor"`

          default: federated_identity_actor

        - `issuer: string`

        - `subject: string`

        - `audience: optional array of string`

        - `ip_address: optional string or null`

        - `user_agent: optional string or null`

      - `FederatedActor object`

        An external identity asserted by a trusted provider — a cloud-provider
        gateway or a customer-registered federation issuer — acting without an
        Anthropic-provisioned account or service account.

        - `type: optional "federated_actor"`

          default: federated_actor

        - `provider: Aws or Azure or Gcp or Oidc`

          - `Aws object`

            Asserting party: the AWS account the organization is bound to.

            - `type: optional "aws"`

              default: aws

            - `account_id: string`

            - `signed_principal: string`

              The AWS-signed ARN of the IAM principal that requested the token.

          - `Azure object`

            Asserting party: the Azure subscription the organization is bound to.

            - `type: optional "azure"`

              default: azure

            - `subscription_id: string`

          - `Gcp object`

            Asserting party: the GCP project the organization is bound to.

            - `type: optional "gcp"`

              default: gcp

            - `project_number: string`

          - `Oidc object`

            Asserting party: a customer-registered OIDC federation issuer.

            - `type: optional "oidc"`

              default: oidc

            - `issuer: optional string or null`

              The federation issuer's URL. Null when the presented credential failed verification.

        - `ip_address: optional string or null`

        - `subject: optional string or null`

          The provider's verified identifier for the caller; its form depends on the provider.

        - `user_agent: optional string or null`

      - `AttestedDeviceActor object`

        An attested mobile device authenticated via Apple App Attest.

        - `type: optional "attested_device_actor"`

          default: attested_device_actor

        - `external_client_id: string`

        - `kid_hash: string`

        - `ip_address: optional string or null`

        - `user_agent: optional string or null`

    - `claude_chat_id: string`

      The chat conversation that was viewed, e.g. "claude_chat_01Ab...".

    - `id: optional string`

      Unique identifier for the activity e.g. 'activity_abcd1234'

    - `claude_project_id: optional string or null`

      The project the chat belongs to, if any, e.g. "claude_proj_01Ab...".

    - `created_at: optional string`

      When this activity occurred.

      format: date-time

    - `organization_id: optional string or null`

      Organization ID this activity is associated with

    - `organization_uuid: optional string or null`

      Organization UUID where the activity occurred. Null when the activity is not tied to an organization (for example, login and logout events or calls to the Compliance API).

  - `ClaudeCodeApprovalsOrgPolicyUpdated object`

    An admin changed the organization policy setting of Claude Approvals for one GitHub organization: whether its policy applies, or which repository holds it.

    - `type: optional "claude_code_approvals_org_policy_updated"`

      default: claude_code_approvals_org_policy_updated

    - `actor: APIActor or UserActor or UnauthenticatedUserActor or 9 more`

      - `APIActor object`

        - `type: optional "api_actor"`

          default: api_actor

        - `api_key_id: string`

        - `ip_address: string`

        - `user_agent: string`

      - `UserActor object`

        - `type: optional "user_actor"`

          default: user_actor

        - `email_address: string`

          format: email

        - `ip_address: string`

        - `user_agent: string`

        - `user_id: string`

      - `UnauthenticatedUserActor object`

        - `type: optional "unauthenticated_user_actor"`

          default: unauthenticated_user_actor

        - `ip_address: string`

        - `user_agent: string`

        - `unauthenticated_email_address: optional string or null`

          format: email

      - `AnthropicActor object`

        - `type: optional "anthropic_actor"`

          default: anthropic_actor

        - `email_address: optional string or null`

          format: email

      - `SystemActor object`

        Automated background processing performed by Anthropic systems, acting
        without a user or customer credential.

        - `type: optional "system_actor"`

          default: system_actor

        - `service: optional string or null`

          Name of the automated process that performed the action, when known.

      - `AgentActor object`

        An agent acting under its own identity rather than a user's.

        - `type: optional "agent_actor"`

          default: agent_actor

        - `agent_id: string`

          The agent's ID, such as "cagt_01HX...".

      - `AdminAPIKeyActor object`

        - `type: optional "admin_api_key_actor"`

          default: admin_api_key_actor

        - `admin_api_key_id: string`

        - `ip_address: string`

        - `user_agent: string`

      - `ServiceAccountActor object`

        - `type: optional "service_account_actor"`

          default: service_account_actor

        - `ip_address: string`

        - `service_account_id: string`

        - `user_agent: string`

      - `ScimDirectorySyncActor object`

        - `type: optional "scim_directory_sync_actor"`

          default: scim_directory_sync_actor

        - `directory_id: string`

        - `workos_event_id: string`

        - `idp_connection_type: optional string or null`

      - `FederatedIdentityActor object`

        A federated external workload authenticated via a verified OIDC token.

        Carries the verified issuer, subject, and audience claims from the
        presented JWT.

        - `type: optional "federated_identity_actor"`

          default: federated_identity_actor

        - `issuer: string`

        - `subject: string`

        - `audience: optional array of string`

        - `ip_address: optional string or null`

        - `user_agent: optional string or null`

      - `FederatedActor object`

        An external identity asserted by a trusted provider — a cloud-provider
        gateway or a customer-registered federation issuer — acting without an
        Anthropic-provisioned account or service account.

        - `type: optional "federated_actor"`

          default: federated_actor

        - `provider: Aws or Azure or Gcp or Oidc`

          - `Aws object`

            Asserting party: the AWS account the organization is bound to.

            - `type: optional "aws"`

              default: aws

            - `account_id: string`

            - `signed_principal: string`

              The AWS-signed ARN of the IAM principal that requested the token.

          - `Azure object`

            Asserting party: the Azure subscription the organization is bound to.

            - `type: optional "azure"`

              default: azure

            - `subscription_id: string`

          - `Gcp object`

            Asserting party: the GCP project the organization is bound to.

            - `type: optional "gcp"`

              default: gcp

            - `project_number: string`

          - `Oidc object`

            Asserting party: a customer-registered OIDC federation issuer.

            - `type: optional "oidc"`

              default: oidc

            - `issuer: optional string or null`

              The federation issuer's URL. Null when the presented credential failed verification.

        - `ip_address: optional string or null`

        - `subject: optional string or null`

          The provider's verified identifier for the caller; its form depends on the provider.

        - `user_agent: optional string or null`

      - `AttestedDeviceActor object`

        An attested mobile device authenticated via Apple App Attest.

        - `type: optional "attested_device_actor"`

          default: attested_device_actor

        - `external_client_id: string`

        - `kid_hash: string`

        - `ip_address: optional string or null`

        - `user_agent: optional string or null`

    - `enabled: boolean`

      Whether the policy applies after the update.

    - `github_account_id: number`

      Numeric GitHub ID of the GitHub organization that the policy applies to.

    - `id: optional string`

      Unique identifier for the activity e.g. 'activity_abcd1234'

    - `created_at: optional string`

      When this activity occurred.

      format: date-time

    - `ghe_configuration_id: optional number or null`

      ID of the GitHub Enterprise Server configuration that the GitHub organization is on. Null for github.com.

    - `github_repository_id: optional number or null`

      Numeric GitHub ID of the repository that holds the policy after the update. Null for the GitHub organization's own `claude-config`.

    - `organization_id: optional string or null`

      Organization ID this activity is associated with

    - `organization_uuid: optional string or null`

      Organization UUID where the activity occurred. Null when the activity is not tied to an organization (for example, login and logout events or calls to the Compliance API).

    - `repository_ghe_configuration_id: optional number or null`

      ID of the GitHub Enterprise Server configuration that the repository is on. Null for github.com, and where `github_repository_id` is null.

  - `ClaudeCodeApprovalsOrgSettingsUpdated object`

    Claude Approvals was set to on or off for the whole Claude organization. When the actor is a person, that person set it in the organization's settings. With a `system_actor`, a policy file in one of the organization's repositories turned it on. With an `anthropic_actor`, Anthropic staff turned it off. These last two happen only where the organization had no saved value.

    - `type: optional "claude_code_approvals_org_settings_updated"`

      default: claude_code_approvals_org_settings_updated

    - `actor: APIActor or UserActor or UnauthenticatedUserActor or 9 more`

      - `APIActor object`

        - `type: optional "api_actor"`

          default: api_actor

        - `api_key_id: string`

        - `ip_address: string`

        - `user_agent: string`

      - `UserActor object`

        - `type: optional "user_actor"`

          default: user_actor

        - `email_address: string`

          format: email

        - `ip_address: string`

        - `user_agent: string`

        - `user_id: string`

      - `UnauthenticatedUserActor object`

        - `type: optional "unauthenticated_user_actor"`

          default: unauthenticated_user_actor

        - `ip_address: string`

        - `user_agent: string`

        - `unauthenticated_email_address: optional string or null`

          format: email

      - `AnthropicActor object`

        - `type: optional "anthropic_actor"`

          default: anthropic_actor

        - `email_address: optional string or null`

          format: email

      - `SystemActor object`

        Automated background processing performed by Anthropic systems, acting
        without a user or customer credential.

        - `type: optional "system_actor"`

          default: system_actor

        - `service: optional string or null`

          Name of the automated process that performed the action, when known.

      - `AgentActor object`

        An agent acting under its own identity rather than a user's.

        - `type: optional "agent_actor"`

          default: agent_actor

        - `agent_id: string`

          The agent's ID, such as "cagt_01HX...".

      - `AdminAPIKeyActor object`

        - `type: optional "admin_api_key_actor"`

          default: admin_api_key_actor

        - `admin_api_key_id: string`

        - `ip_address: string`

        - `user_agent: string`

      - `ServiceAccountActor object`

        - `type: optional "service_account_actor"`

          default: service_account_actor

        - `ip_address: string`

        - `service_account_id: string`

        - `user_agent: string`

      - `ScimDirectorySyncActor object`

        - `type: optional "scim_directory_sync_actor"`

          default: scim_directory_sync_actor

        - `directory_id: string`

        - `workos_event_id: string`

        - `idp_connection_type: optional string or null`

      - `FederatedIdentityActor object`

        A federated external workload authenticated via a verified OIDC token.

        Carries the verified issuer, subject, and audience claims from the
        presented JWT.

        - `type: optional "federated_identity_actor"`

          default: federated_identity_actor

        - `issuer: string`

        - `subject: string`

        - `audience: optional array of string`

        - `ip_address: optional string or null`

        - `user_agent: optional string or null`

      - `FederatedActor object`

        An external identity asserted by a trusted provider — a cloud-provider
        gateway or a customer-registered federation issuer — acting without an
        Anthropic-provisioned account or service account.

        - `type: optional "federated_actor"`

          default: federated_actor

        - `provider: Aws or Azure or Gcp or Oidc`

          - `Aws object`

            Asserting party: the AWS account the organization is bound to.

            - `type: optional "aws"`

              default: aws

            - `account_id: string`

            - `signed_principal: string`

              The AWS-signed ARN of the IAM principal that requested the token.

          - `Azure object`

            Asserting party: the Azure subscription the organization is bound to.

            - `type: optional "azure"`

              default: azure

            - `subscription_id: string`

          - `Gcp object`

            Asserting party: the GCP project the organization is bound to.

            - `type: optional "gcp"`

              default: gcp

            - `project_number: string`

          - `Oidc object`

            Asserting party: a customer-registered OIDC federation issuer.

            - `type: optional "oidc"`

              default: oidc

            - `issuer: optional string or null`

              The federation issuer's URL. Null when the presented credential failed verification.

        - `ip_address: optional string or null`

        - `subject: optional string or null`

          The provider's verified identifier for the caller; its form depends on the provider.

        - `user_agent: optional string or null`

      - `AttestedDeviceActor object`

        An attested mobile device authenticated via Apple App Attest.

        - `type: optional "attested_device_actor"`

          default: attested_device_actor

        - `external_client_id: string`

        - `kid_hash: string`

        - `ip_address: optional string or null`

        - `user_agent: optional string or null`

    - `enabled: boolean`

      True when the organization allows Claude Approvals: it can run in repositories that have a policy file, unless it is turned off for the repository or its GitHub organization. False when it is blocked for the whole Claude organization; a policy file merged later doesn't turn it on.

    - `id: optional string`

      Unique identifier for the activity e.g. 'activity_abcd1234'

    - `created_at: optional string`

      When this activity occurred.

      format: date-time

    - `organization_id: optional string or null`

      Organization ID this activity is associated with

    - `organization_uuid: optional string or null`

      Organization UUID where the activity occurred. Null when the activity is not tied to an organization (for example, login and logout events or calls to the Compliance API).

  - `ClaudeCodeCredentialRevoked object`

    A Claude Code credential (runner pool key, agent proxy key, runner token, or session token) was revoked. The credential itself is never recorded.

    - `type: optional "claude_code_credential_revoked"`

      default: claude_code_credential_revoked

    - `actor: APIActor or UserActor or UnauthenticatedUserActor or 9 more`

      - `APIActor object`

        - `type: optional "api_actor"`

          default: api_actor

        - `api_key_id: string`

        - `ip_address: string`

        - `user_agent: string`

      - `UserActor object`

        - `type: optional "user_actor"`

          default: user_actor

        - `email_address: string`

          format: email

        - `ip_address: string`

        - `user_agent: string`

        - `user_id: string`

      - `UnauthenticatedUserActor object`

        - `type: optional "unauthenticated_user_actor"`

          default: unauthenticated_user_actor

        - `ip_address: string`

        - `user_agent: string`

        - `unauthenticated_email_address: optional string or null`

          format: email

      - `AnthropicActor object`

        - `type: optional "anthropic_actor"`

          default: anthropic_actor

        - `email_address: optional string or null`

          format: email

      - `SystemActor object`

        Automated background processing performed by Anthropic systems, acting
        without a user or customer credential.

        - `type: optional "system_actor"`

          default: system_actor

        - `service: optional string or null`

          Name of the automated process that performed the action, when known.

      - `AgentActor object`

        An agent acting under its own identity rather than a user's.

        - `type: optional "agent_actor"`

          default: agent_actor

        - `agent_id: string`

          The agent's ID, such as "cagt_01HX...".

      - `AdminAPIKeyActor object`

        - `type: optional "admin_api_key_actor"`

          default: admin_api_key_actor

        - `admin_api_key_id: string`

        - `ip_address: string`

        - `user_agent: string`

      - `ServiceAccountActor object`

        - `type: optional "service_account_actor"`

          default: service_account_actor

        - `ip_address: string`

        - `service_account_id: string`

        - `user_agent: string`

      - `ScimDirectorySyncActor object`

        - `type: optional "scim_directory_sync_actor"`

          default: scim_directory_sync_actor

        - `directory_id: string`

        - `workos_event_id: string`

        - `idp_connection_type: optional string or null`

      - `FederatedIdentityActor object`

        A federated external workload authenticated via a verified OIDC token.

        Carries the verified issuer, subject, and audience claims from the
        presented JWT.

        - `type: optional "federated_identity_actor"`

          default: federated_identity_actor

        - `issuer: string`

        - `subject: string`

        - `audience: optional array of string`

        - `ip_address: optional string or null`

        - `user_agent: optional string or null`

      - `FederatedActor object`

        An external identity asserted by a trusted provider — a cloud-provider
        gateway or a customer-registered federation issuer — acting without an
        Anthropic-provisioned account or service account.

        - `type: optional "federated_actor"`

          default: federated_actor

        - `provider: Aws or Azure or Gcp or Oidc`

          - `Aws object`

            Asserting party: the AWS account the organization is bound to.

            - `type: optional "aws"`

              default: aws

            - `account_id: string`

            - `signed_principal: string`

              The AWS-signed ARN of the IAM principal that requested the token.

          - `Azure object`

            Asserting party: the Azure subscription the organization is bound to.

            - `type: optional "azure"`

              default: azure

            - `subscription_id: string`

          - `Gcp object`

            Asserting party: the GCP project the organization is bound to.

            - `type: optional "gcp"`

              default: gcp

            - `project_number: string`

          - `Oidc object`

            Asserting party: a customer-registered OIDC federation issuer.

            - `type: optional "oidc"`

              default: oidc

            - `issuer: optional string or null`

              The federation issuer's URL. Null when the presented credential failed verification.

        - `ip_address: optional string or null`

        - `subject: optional string or null`

          The provider's verified identifier for the caller; its form depends on the provider.

        - `user_agent: optional string or null`

      - `AttestedDeviceActor object`

        An attested mobile device authenticated via Apple App Attest.

        - `type: optional "attested_device_actor"`

          default: attested_device_actor

        - `external_client_id: string`

        - `kid_hash: string`

        - `ip_address: optional string or null`

        - `user_agent: optional string or null`

    - `credential_type: "agent_proxy_key" or "runner_pool_key" or "runner_token" or 2 more`

      The kind of credential the revoked target identifies, when known. Subject-targeted revocations cascade to every credential delegated from the target regardless of kind; this field describes the target itself, not the full set of credentials the cascade reached. For a revocation submitted as a pasted credential the kind is best-effort and may be inaccurate; the recorded jti and the revocation itself are unaffected.

      - `"agent_proxy_key"`

      - `"runner_pool_key"`

      - `"runner_token"`

      - `"session_token"`

      - `"unspecified"`

    - `id: optional string`

      Unique identifier for the activity e.g. 'activity_abcd1234'

    - `agent_id: optional string or null`

      The agent identity whose Claude Code credentials were revoked, when revocation targeted every session created by an agent identity, e.g. "cagt_01HX...".

    - `created_at: optional string`

      When this activity occurred.

      format: date-time

    - `delegating_jti: optional string or null`

      The credential identifier whose delegated credentials were revoked (a chain revoke): every credential delegated from this one was revoked, but the credential itself was not. Distinct from `jti`, which records a revocation of the credential itself and its delegates.

    - `jti: optional string or null`

      The unique identifier of the revoked credential, recorded in its canonical form. Revoking a runner pool key also revokes every runner and session token delegated from it. A revocation submitted as a pasted credential is recorded by that credential's identifier.

    - `organization_id: optional string or null`

      Organization ID this activity is associated with

    - `organization_uuid: optional string or null`

      Organization UUID where the activity occurred. Null when the activity is not tied to an organization (for example, login and logout events or calls to the Compliance API).

    - `runner_id: optional string or null`

      The runner whose credentials were revoked, when revocation targeted every credential delegated from the runner, e.g. "ccrunner_01HX...".

    - `runner_pool_id: optional string or null`

      The runner pool whose credentials were revoked, when revocation targeted every credential delegated from the pool, e.g. "ccpool_01HX...".

    - `session_id: optional string or null`

      The session whose credentials were revoked, when revocation targeted every credential delegated from the session, e.g. "cse_01HX...".

    - `user_id: optional string or null`

      The user whose Claude Code credentials were revoked, when revocation targeted every credential minted for a user. Carries the user's tagged account ID, e.g. "user_01HX..." — the only form the revocation API accepts, so the field joins against other activities' account identifiers and never carries an email.

  - `ClaudeCodeReviewConfigUpdated object`

    Claude Code Review configuration was enabled/disabled for an org.

    - `type: optional "claude_code_review_config_updated"`

      default: claude_code_review_config_updated

    - `actor: APIActor or UserActor or UnauthenticatedUserActor or 9 more`

      - `APIActor object`

        - `type: optional "api_actor"`

          default: api_actor

        - `api_key_id: string`

        - `ip_address: string`

        - `user_agent: string`

      - `UserActor object`

        - `type: optional "user_actor"`

          default: user_actor

        - `email_address: string`

          format: email

        - `ip_address: string`

        - `user_agent: string`

        - `user_id: string`

      - `UnauthenticatedUserActor object`

        - `type: optional "unauthenticated_user_actor"`

          default: unauthenticated_user_actor

        - `ip_address: string`

        - `user_agent: string`

        - `unauthenticated_email_address: optional string or null`

          format: email

      - `AnthropicActor object`

        - `type: optional "anthropic_actor"`

          default: anthropic_actor

        - `email_address: optional string or null`

          format: email

      - `SystemActor object`

        Automated background processing performed by Anthropic systems, acting
        without a user or customer credential.

        - `type: optional "system_actor"`

          default: system_actor

        - `service: optional string or null`

          Name of the automated process that performed the action, when known.

      - `AgentActor object`

        An agent acting under its own identity rather than a user's.

        - `type: optional "agent_actor"`

          default: agent_actor

        - `agent_id: string`

          The agent's ID, such as "cagt_01HX...".

      - `AdminAPIKeyActor object`

        - `type: optional "admin_api_key_actor"`

          default: admin_api_key_actor

        - `admin_api_key_id: string`

        - `ip_address: string`

        - `user_agent: string`

      - `ServiceAccountActor object`

        - `type: optional "service_account_actor"`

          default: service_account_actor

        - `ip_address: string`

        - `service_account_id: string`

        - `user_agent: string`

      - `ScimDirectorySyncActor object`

        - `type: optional "scim_directory_sync_actor"`

          default: scim_directory_sync_actor

        - `directory_id: string`

        - `workos_event_id: string`

        - `idp_connection_type: optional string or null`

      - `FederatedIdentityActor object`

        A federated external workload authenticated via a verified OIDC token.

        Carries the verified issuer, subject, and audience claims from the
        presented JWT.

        - `type: optional "federated_identity_actor"`

          default: federated_identity_actor

        - `issuer: string`

        - `subject: string`

        - `audience: optional array of string`

        - `ip_address: optional string or null`

        - `user_agent: optional string or null`

      - `FederatedActor object`

        An external identity asserted by a trusted provider — a cloud-provider
        gateway or a customer-registered federation issuer — acting without an
        Anthropic-provisioned account or service account.

        - `type: optional "federated_actor"`

          default: federated_actor

        - `provider: Aws or Azure or Gcp or Oidc`

          - `Aws object`

            Asserting party: the AWS account the organization is bound to.

            - `type: optional "aws"`

              default: aws

            - `account_id: string`

            - `signed_principal: string`

              The AWS-signed ARN of the IAM principal that requested the token.

          - `Azure object`

            Asserting party: the Azure subscription the organization is bound to.

            - `type: optional "azure"`

              default: azure

            - `subscription_id: string`

          - `Gcp object`

            Asserting party: the GCP project the organization is bound to.

            - `type: optional "gcp"`

              default: gcp

            - `project_number: string`

          - `Oidc object`

            Asserting party: a customer-registered OIDC federation issuer.

            - `type: optional "oidc"`

              default: oidc

            - `issuer: optional string or null`

              The federation issuer's URL. Null when the presented credential failed verification.

        - `ip_address: optional string or null`

        - `subject: optional string or null`

          The provider's verified identifier for the caller; its form depends on the provider.

        - `user_agent: optional string or null`

      - `AttestedDeviceActor object`

        An attested mobile device authenticated via Apple App Attest.

        - `type: optional "attested_device_actor"`

          default: attested_device_actor

        - `external_client_id: string`

        - `kid_hash: string`

        - `ip_address: optional string or null`

        - `user_agent: optional string or null`

    - `enabled: boolean`

      Whether code review is now enabled

    - `id: optional string`

      Unique identifier for the activity e.g. 'activity_abcd1234'

    - `created_at: optional string`

      When this activity occurred.

      format: date-time

    - `environment_id: optional string or null`

      Environment used for code review

    - `model: optional string or null`

      Model configured for code review

    - `organization_id: optional string or null`

      Organization ID this activity is associated with

    - `organization_uuid: optional string or null`

      Organization UUID where the activity occurred. Null when the activity is not tied to an organization (for example, login and logout events or calls to the Compliance API).

    - `per_review_limit_usd: optional string or null`

      Per-review spend limit in USD

    - `previous_enabled: optional boolean or null`

      Whether code review was enabled before the change. Absent when no configuration existed before this update.

    - `previous_environment_id: optional string or null`

      Environment used for code review before the change. Absent when no configuration existed before this update or no environment was set.

    - `previous_model: optional string or null`

      Model configured for code review before the change. Absent when no configuration existed before this update or no model was set.

    - `previous_per_review_limit_usd: optional string or null`

      Per-review spend limit in USD before the change. Absent when no configuration existed before this update or no limit was set.

    - `previous_repo_monthly_limit_usd_cents: optional number or null`

      Default monthly Code Review spend limit before the change, in US cents. It applied to each repository that didn't have its own limit. Absent when a default wasn't set.

    - `previous_review_level: optional string or null`

      Review level set for the organization's code reviews before the change: "low" (Quick), "medium" (Standard) or "high" (Deep). Absent when no configuration existed before this update or no level was set.

    - `previous_show_tips: optional boolean or null`

      Whether tip-style pull-request comments were enabled before the change. Absent when no configuration existed before this update.

    - `previous_verification_enabled: optional boolean or null`

      Whether the verification stage of code review was enabled for the organization before the change. Absent when no configuration existed before this update or no preference was set.

    - `repo_monthly_limit_usd_cents: optional number or null`

      Default monthly Code Review spend limit after the change, in US cents. It applies to each repository that doesn't have its own limit. Absent when a default isn't set.

    - `review_level: optional string or null`

      Review level now set for the organization's code reviews: "low" (Quick), "medium" (Standard) or "high" (Deep). Repositories without their own level use this one. Absent when no level is set; the default level, Standard, then applies.

    - `show_tips: optional boolean or null`

      Whether tip-style pull-request comments are now enabled

    - `verification_enabled: optional boolean or null`

      Whether the verification stage of code review is now enabled for the organization. Absent when the organization has not set a preference and the default applies.

  - `ClaudeCodeReviewPromoEnrolled object`

    An organization admin enrolled the organization in a Claude Code Review promotion, for example by claiming promotional credits.

    - `type: optional "claude_code_review_promo_enrolled"`

      default: claude_code_review_promo_enrolled

    - `actor: APIActor or UserActor or UnauthenticatedUserActor or 9 more`

      - `APIActor object`

        - `type: optional "api_actor"`

          default: api_actor

        - `api_key_id: string`

        - `ip_address: string`

        - `user_agent: string`

      - `UserActor object`

        - `type: optional "user_actor"`

          default: user_actor

        - `email_address: string`

          format: email

        - `ip_address: string`

        - `user_agent: string`

        - `user_id: string`

      - `UnauthenticatedUserActor object`

        - `type: optional "unauthenticated_user_actor"`

          default: unauthenticated_user_actor

        - `ip_address: string`

        - `user_agent: string`

        - `unauthenticated_email_address: optional string or null`

          format: email

      - `AnthropicActor object`

        - `type: optional "anthropic_actor"`

          default: anthropic_actor

        - `email_address: optional string or null`

          format: email

      - `SystemActor object`

        Automated background processing performed by Anthropic systems, acting
        without a user or customer credential.

        - `type: optional "system_actor"`

          default: system_actor

        - `service: optional string or null`

          Name of the automated process that performed the action, when known.

      - `AgentActor object`

        An agent acting under its own identity rather than a user's.

        - `type: optional "agent_actor"`

          default: agent_actor

        - `agent_id: string`

          The agent's ID, such as "cagt_01HX...".

      - `AdminAPIKeyActor object`

        - `type: optional "admin_api_key_actor"`

          default: admin_api_key_actor

        - `admin_api_key_id: string`

        - `ip_address: string`

        - `user_agent: string`

      - `ServiceAccountActor object`

        - `type: optional "service_account_actor"`

          default: service_account_actor

        - `ip_address: string`

        - `service_account_id: string`

        - `user_agent: string`

      - `ScimDirectorySyncActor object`

        - `type: optional "scim_directory_sync_actor"`

          default: scim_directory_sync_actor

        - `directory_id: string`

        - `workos_event_id: string`

        - `idp_connection_type: optional string or null`

      - `FederatedIdentityActor object`

        A federated external workload authenticated via a verified OIDC token.

        Carries the verified issuer, subject, and audience claims from the
        presented JWT.

        - `type: optional "federated_identity_actor"`

          default: federated_identity_actor

        - `issuer: string`

        - `subject: string`

        - `audience: optional array of string`

        - `ip_address: optional string or null`

        - `user_agent: optional string or null`

      - `FederatedActor object`

        An external identity asserted by a trusted provider — a cloud-provider
        gateway or a customer-registered federation issuer — acting without an
        Anthropic-provisioned account or service account.

        - `type: optional "federated_actor"`

          default: federated_actor

        - `provider: Aws or Azure or Gcp or Oidc`

          - `Aws object`

            Asserting party: the AWS account the organization is bound to.

            - `type: optional "aws"`

              default: aws

            - `account_id: string`

            - `signed_principal: string`

              The AWS-signed ARN of the IAM principal that requested the token.

          - `Azure object`

            Asserting party: the Azure subscription the organization is bound to.

            - `type: optional "azure"`

              default: azure

            - `subscription_id: string`

          - `Gcp object`

            Asserting party: the GCP project the organization is bound to.

            - `type: optional "gcp"`

              default: gcp

            - `project_number: string`

          - `Oidc object`

            Asserting party: a customer-registered OIDC federation issuer.

            - `type: optional "oidc"`

              default: oidc

            - `issuer: optional string or null`

              The federation issuer's URL. Null when the presented credential failed verification.

        - `ip_address: optional string or null`

        - `subject: optional string or null`

          The provider's verified identifier for the caller; its form depends on the provider.

        - `user_agent: optional string or null`

      - `AttestedDeviceActor object`

        An attested mobile device authenticated via Apple App Attest.

        - `type: optional "attested_device_actor"`

          default: attested_device_actor

        - `external_client_id: string`

        - `kid_hash: string`

        - `ip_address: optional string or null`

        - `user_agent: optional string or null`

    - `promo_id: string`

      Identifier of the promotion the organization enrolled in.

    - `id: optional string`

      Unique identifier for the activity e.g. 'activity_abcd1234'

    - `created_at: optional string`

      When this activity occurred.

      format: date-time

    - `expires_at: optional string or null`

      When the organization's promotional access or credits expire.

      format: date-time

    - `organization_id: optional string or null`

      Organization ID this activity is associated with

    - `organization_uuid: optional string or null`

      Organization UUID where the activity occurred. Null when the activity is not tied to an organization (for example, login and logout events or calls to the Compliance API).

  - `ClaudeCodeReviewRepositoryAdded object`

    A repository was added to org-level Claude Code Review configuration.

    - `type: optional "claude_code_review_repository_added"`

      default: claude_code_review_repository_added

    - `actor: APIActor or UserActor or UnauthenticatedUserActor or 9 more`

      - `APIActor object`

        - `type: optional "api_actor"`

          default: api_actor

        - `api_key_id: string`

        - `ip_address: string`

        - `user_agent: string`

      - `UserActor object`

        - `type: optional "user_actor"`

          default: user_actor

        - `email_address: string`

          format: email

        - `ip_address: string`

        - `user_agent: string`

        - `user_id: string`

      - `UnauthenticatedUserActor object`

        - `type: optional "unauthenticated_user_actor"`

          default: unauthenticated_user_actor

        - `ip_address: string`

        - `user_agent: string`

        - `unauthenticated_email_address: optional string or null`

          format: email

      - `AnthropicActor object`

        - `type: optional "anthropic_actor"`

          default: anthropic_actor

        - `email_address: optional string or null`

          format: email

      - `SystemActor object`

        Automated background processing performed by Anthropic systems, acting
        without a user or customer credential.

        - `type: optional "system_actor"`

          default: system_actor

        - `service: optional string or null`

          Name of the automated process that performed the action, when known.

      - `AgentActor object`

        An agent acting under its own identity rather than a user's.

        - `type: optional "agent_actor"`

          default: agent_actor

        - `agent_id: string`

          The agent's ID, such as "cagt_01HX...".

      - `AdminAPIKeyActor object`

        - `type: optional "admin_api_key_actor"`

          default: admin_api_key_actor

        - `admin_api_key_id: string`

        - `ip_address: string`

        - `user_agent: string`

      - `ServiceAccountActor object`

        - `type: optional "service_account_actor"`

          default: service_account_actor

        - `ip_address: string`

        - `service_account_id: string`

        - `user_agent: string`

      - `ScimDirectorySyncActor object`

        - `type: optional "scim_directory_sync_actor"`

          default: scim_directory_sync_actor

        - `directory_id: string`

        - `workos_event_id: string`

        - `idp_connection_type: optional string or null`

      - `FederatedIdentityActor object`

        A federated external workload authenticated via a verified OIDC token.

        Carries the verified issuer, subject, and audience claims from the
        presented JWT.

        - `type: optional "federated_identity_actor"`

          default: federated_identity_actor

        - `issuer: string`

        - `subject: string`

        - `audience: optional array of string`

        - `ip_address: optional string or null`

        - `user_agent: optional string or null`

      - `FederatedActor object`

        An external identity asserted by a trusted provider — a cloud-provider
        gateway or a customer-registered federation issuer — acting without an
        Anthropic-provisioned account or service account.

        - `type: optional "federated_actor"`

          default: federated_actor

        - `provider: Aws or Azure or Gcp or Oidc`

          - `Aws object`

            Asserting party: the AWS account the organization is bound to.

            - `type: optional "aws"`

              default: aws

            - `account_id: string`

            - `signed_principal: string`

              The AWS-signed ARN of the IAM principal that requested the token.

          - `Azure object`

            Asserting party: the Azure subscription the organization is bound to.

            - `type: optional "azure"`

              default: azure

            - `subscription_id: string`

          - `Gcp object`

            Asserting party: the GCP project the organization is bound to.

            - `type: optional "gcp"`

              default: gcp

            - `project_number: string`

          - `Oidc object`

            Asserting party: a customer-registered OIDC federation issuer.

            - `type: optional "oidc"`

              default: oidc

            - `issuer: optional string or null`

              The federation issuer's URL. Null when the presented credential failed verification.

        - `ip_address: optional string or null`

        - `subject: optional string or null`

          The provider's verified identifier for the caller; its form depends on the provider.

        - `user_agent: optional string or null`

      - `AttestedDeviceActor object`

        An attested mobile device authenticated via Apple App Attest.

        - `type: optional "attested_device_actor"`

          default: attested_device_actor

        - `external_client_id: string`

        - `kid_hash: string`

        - `ip_address: optional string or null`

        - `user_agent: optional string or null`

    - `config_id: string`

      ID of the repository configuration

    - `repo_name: string`

      Repository name

    - `repo_owner: string`

      Repository owner (GitHub org/user)

    - `trigger_mode: string`

      When code review is triggered

    - `id: optional string`

      Unique identifier for the activity e.g. 'activity_abcd1234'

    - `created_at: optional string`

      When this activity occurred.

      format: date-time

    - `organization_id: optional string or null`

      Organization ID this activity is associated with

    - `organization_uuid: optional string or null`

      Organization UUID where the activity occurred. Null when the activity is not tied to an organization (for example, login and logout events or calls to the Compliance API).

  - `ClaudeCodeReviewRepositoryRemoved object`

    A repository was removed from org-level Claude Code Review configuration.

    - `type: optional "claude_code_review_repository_removed"`

      default: claude_code_review_repository_removed

    - `actor: APIActor or UserActor or UnauthenticatedUserActor or 9 more`

      - `APIActor object`

        - `type: optional "api_actor"`

          default: api_actor

        - `api_key_id: string`

        - `ip_address: string`

        - `user_agent: string`

      - `UserActor object`

        - `type: optional "user_actor"`

          default: user_actor

        - `email_address: string`

          format: email

        - `ip_address: string`

        - `user_agent: string`

        - `user_id: string`

      - `UnauthenticatedUserActor object`

        - `type: optional "unauthenticated_user_actor"`

          default: unauthenticated_user_actor

        - `ip_address: string`

        - `user_agent: string`

        - `unauthenticated_email_address: optional string or null`

          format: email

      - `AnthropicActor object`

        - `type: optional "anthropic_actor"`

          default: anthropic_actor

        - `email_address: optional string or null`

          format: email

      - `SystemActor object`

        Automated background processing performed by Anthropic systems, acting
        without a user or customer credential.

        - `type: optional "system_actor"`

          default: system_actor

        - `service: optional string or null`

          Name of the automated process that performed the action, when known.

      - `AgentActor object`

        An agent acting under its own identity rather than a user's.

        - `type: optional "agent_actor"`

          default: agent_actor

        - `agent_id: string`

          The agent's ID, such as "cagt_01HX...".

      - `AdminAPIKeyActor object`

        - `type: optional "admin_api_key_actor"`

          default: admin_api_key_actor

        - `admin_api_key_id: string`

        - `ip_address: string`

        - `user_agent: string`

      - `ServiceAccountActor object`

        - `type: optional "service_account_actor"`

          default: service_account_actor

        - `ip_address: string`

        - `service_account_id: string`

        - `user_agent: string`

      - `ScimDirectorySyncActor object`

        - `type: optional "scim_directory_sync_actor"`

          default: scim_directory_sync_actor

        - `directory_id: string`

        - `workos_event_id: string`

        - `idp_connection_type: optional string or null`

      - `FederatedIdentityActor object`

        A federated external workload authenticated via a verified OIDC token.

        Carries the verified issuer, subject, and audience claims from the
        presented JWT.

        - `type: optional "federated_identity_actor"`

          default: federated_identity_actor

        - `issuer: string`

        - `subject: string`

        - `audience: optional array of string`

        - `ip_address: optional string or null`

        - `user_agent: optional string or null`

      - `FederatedActor object`

        An external identity asserted by a trusted provider — a cloud-provider
        gateway or a customer-registered federation issuer — acting without an
        Anthropic-provisioned account or service account.

        - `type: optional "federated_actor"`

          default: federated_actor

        - `provider: Aws or Azure or Gcp or Oidc`

          - `Aws object`

            Asserting party: the AWS account the organization is bound to.

            - `type: optional "aws"`

              default: aws

            - `account_id: string`

            - `signed_principal: string`

              The AWS-signed ARN of the IAM principal that requested the token.

          - `Azure object`

            Asserting party: the Azure subscription the organization is bound to.

            - `type: optional "azure"`

              default: azure

            - `subscription_id: string`

          - `Gcp object`

            Asserting party: the GCP project the organization is bound to.

            - `type: optional "gcp"`

              default: gcp

            - `project_number: string`

          - `Oidc object`

            Asserting party: a customer-registered OIDC federation issuer.

            - `type: optional "oidc"`

              default: oidc

            - `issuer: optional string or null`

              The federation issuer's URL. Null when the presented credential failed verification.

        - `ip_address: optional string or null`

        - `subject: optional string or null`

          The provider's verified identifier for the caller; its form depends on the provider.

        - `user_agent: optional string or null`

      - `AttestedDeviceActor object`

        An attested mobile device authenticated via Apple App Attest.

        - `type: optional "attested_device_actor"`

          default: attested_device_actor

        - `external_client_id: string`

        - `kid_hash: string`

        - `ip_address: optional string or null`

        - `user_agent: optional string or null`

    - `config_id: string`

      ID of the deleted repository configuration

    - `repo_name: string`

      Repository name at deletion time

    - `repo_owner: string`

      Repository owner at deletion time

    - `id: optional string`

      Unique identifier for the activity e.g. 'activity_abcd1234'

    - `created_at: optional string`

      When this activity occurred.

      format: date-time

    - `organization_id: optional string or null`

      Organization ID this activity is associated with

    - `organization_uuid: optional string or null`

      Organization UUID where the activity occurred. Null when the activity is not tied to an organization (for example, login and logout events or calls to the Compliance API).

  - `ClaudeCodeReviewRepositoryUpdated object`

    A Claude Code Review repository configuration was updated.

    - `type: optional "claude_code_review_repository_updated"`

      default: claude_code_review_repository_updated

    - `actor: APIActor or UserActor or UnauthenticatedUserActor or 9 more`

      - `APIActor object`

        - `type: optional "api_actor"`

          default: api_actor

        - `api_key_id: string`

        - `ip_address: string`

        - `user_agent: string`

      - `UserActor object`

        - `type: optional "user_actor"`

          default: user_actor

        - `email_address: string`

          format: email

        - `ip_address: string`

        - `user_agent: string`

        - `user_id: string`

      - `UnauthenticatedUserActor object`

        - `type: optional "unauthenticated_user_actor"`

          default: unauthenticated_user_actor

        - `ip_address: string`

        - `user_agent: string`

        - `unauthenticated_email_address: optional string or null`

          format: email

      - `AnthropicActor object`

        - `type: optional "anthropic_actor"`

          default: anthropic_actor

        - `email_address: optional string or null`

          format: email

      - `SystemActor object`

        Automated background processing performed by Anthropic systems, acting
        without a user or customer credential.

        - `type: optional "system_actor"`

          default: system_actor

        - `service: optional string or null`

          Name of the automated process that performed the action, when known.

      - `AgentActor object`

        An agent acting under its own identity rather than a user's.

        - `type: optional "agent_actor"`

          default: agent_actor

        - `agent_id: string`

          The agent's ID, such as "cagt_01HX...".

      - `AdminAPIKeyActor object`

        - `type: optional "admin_api_key_actor"`

          default: admin_api_key_actor

        - `admin_api_key_id: string`

        - `ip_address: string`

        - `user_agent: string`

      - `ServiceAccountActor object`

        - `type: optional "service_account_actor"`

          default: service_account_actor

        - `ip_address: string`

        - `service_account_id: string`

        - `user_agent: string`

      - `ScimDirectorySyncActor object`

        - `type: optional "scim_directory_sync_actor"`

          default: scim_directory_sync_actor

        - `directory_id: string`

        - `workos_event_id: string`

        - `idp_connection_type: optional string or null`

      - `FederatedIdentityActor object`

        A federated external workload authenticated via a verified OIDC token.

        Carries the verified issuer, subject, and audience claims from the
        presented JWT.

        - `type: optional "federated_identity_actor"`

          default: federated_identity_actor

        - `issuer: string`

        - `subject: string`

        - `audience: optional array of string`

        - `ip_address: optional string or null`

        - `user_agent: optional string or null`

      - `FederatedActor object`

        An external identity asserted by a trusted provider — a cloud-provider
        gateway or a customer-registered federation issuer — acting without an
        Anthropic-provisioned account or service account.

        - `type: optional "federated_actor"`

          default: federated_actor

        - `provider: Aws or Azure or Gcp or Oidc`

          - `Aws object`

            Asserting party: the AWS account the organization is bound to.

            - `type: optional "aws"`

              default: aws

            - `account_id: string`

            - `signed_principal: string`

              The AWS-signed ARN of the IAM principal that requested the token.

          - `Azure object`

            Asserting party: the Azure subscription the organization is bound to.

            - `type: optional "azure"`

              default: azure

            - `subscription_id: string`

          - `Gcp object`

            Asserting party: the GCP project the organization is bound to.

            - `type: optional "gcp"`

              default: gcp

            - `project_number: string`

          - `Oidc object`

            Asserting party: a customer-registered OIDC federation issuer.

            - `type: optional "oidc"`

              default: oidc

            - `issuer: optional string or null`

              The federation issuer's URL. Null when the presented credential failed verification.

        - `ip_address: optional string or null`

        - `subject: optional string or null`

          The provider's verified identifier for the caller; its form depends on the provider.

        - `user_agent: optional string or null`

      - `AttestedDeviceActor object`

        An attested mobile device authenticated via Apple App Attest.

        - `type: optional "attested_device_actor"`

          default: attested_device_actor

        - `external_client_id: string`

        - `kid_hash: string`

        - `ip_address: optional string or null`

        - `user_agent: optional string or null`

    - `config_id: string`

      ID of the repository configuration

    - `repo_name: string`

      Repository name

    - `repo_owner: string`

      Repository owner

    - `id: optional string`

      Unique identifier for the activity e.g. 'activity_abcd1234'

    - `approvals_enabled: optional boolean or null`

      Whether Claude Approvals is turned on after the change, for this repository or, when repo_name is "*", for all repositories of the GitHub organization. True doesn't override an off saved at another level: the repository, its GitHub organization or the whole Claude organization. Absent when no value is saved, which isn't an off (a repository then follows its GitHub organization's value), or when it was off before and after the change.

    - `created_at: optional string`

      When this activity occurred.

      format: date-time

    - `monthly_limit_usd_cents: optional number or null`

      This repository's monthly Code Review spend limit after the change, in US cents. Absent when the repository doesn't have its own limit. In that case, the organization's default (repo_monthly_limit_usd_cents on claude_code_review_config_updated) applies if one is set.

    - `organization_id: optional string or null`

      Organization ID this activity is associated with

    - `organization_uuid: optional string or null`

      Organization UUID where the activity occurred. Null when the activity is not tied to an organization (for example, login and logout events or calls to the Compliance API).

    - `previous_approvals_enabled: optional boolean or null`

      Whether Claude Approvals was turned on before the change. Absent when no value was saved (a repository then followed its GitHub organization's value), or when it was off before and after the change.

    - `previous_monthly_limit_usd_cents: optional number or null`

      Monthly Code Review spend limit, in US cents, set for this repository before the change. Absent when none was set.

    - `previous_review_level: optional string or null`

      Review level set for this repository's code reviews before the change: "low" (Quick), "medium" (Standard) or "high" (Deep). Absent when no level was set.

    - `review_level: optional string or null`

      Review level now set for this repository's code reviews: "low" (Quick), "medium" (Standard) or "high" (Deep). Absent when no level is set; the repository then uses the organization-wide level (review_level on claude_code_review_config_updated), or Standard if none is set.

    - `status: optional string or null`

      Status of the repository configuration after the change: "active" or "disabled". Absent when the change did not set a status.

    - `trigger_mode: optional string or null`

      Updated trigger mode

  - `ClaudeCodeRunnerDeleted object`

    A self-hosted runner was forcibly removed from its pool. Sessions assigned to the runner were returned to the pool queue, unless a session had already been requeued repeatedly, in which case it was marked stuck instead of being requeued again.

    - `type: optional "claude_code_runner_deleted"`

      default: claude_code_runner_deleted

    - `actor: APIActor or UserActor or UnauthenticatedUserActor or 9 more`

      - `APIActor object`

        - `type: optional "api_actor"`

          default: api_actor

        - `api_key_id: string`

        - `ip_address: string`

        - `user_agent: string`

      - `UserActor object`

        - `type: optional "user_actor"`

          default: user_actor

        - `email_address: string`

          format: email

        - `ip_address: string`

        - `user_agent: string`

        - `user_id: string`

      - `UnauthenticatedUserActor object`

        - `type: optional "unauthenticated_user_actor"`

          default: unauthenticated_user_actor

        - `ip_address: string`

        - `user_agent: string`

        - `unauthenticated_email_address: optional string or null`

          format: email

      - `AnthropicActor object`

        - `type: optional "anthropic_actor"`

          default: anthropic_actor

        - `email_address: optional string or null`

          format: email

      - `SystemActor object`

        Automated background processing performed by Anthropic systems, acting
        without a user or customer credential.

        - `type: optional "system_actor"`

          default: system_actor

        - `service: optional string or null`

          Name of the automated process that performed the action, when known.

      - `AgentActor object`

        An agent acting under its own identity rather than a user's.

        - `type: optional "agent_actor"`

          default: agent_actor

        - `agent_id: string`

          The agent's ID, such as "cagt_01HX...".

      - `AdminAPIKeyActor object`

        - `type: optional "admin_api_key_actor"`

          default: admin_api_key_actor

        - `admin_api_key_id: string`

        - `ip_address: string`

        - `user_agent: string`

      - `ServiceAccountActor object`

        - `type: optional "service_account_actor"`

          default: service_account_actor

        - `ip_address: string`

        - `service_account_id: string`

        - `user_agent: string`

      - `ScimDirectorySyncActor object`

        - `type: optional "scim_directory_sync_actor"`

          default: scim_directory_sync_actor

        - `directory_id: string`

        - `workos_event_id: string`

        - `idp_connection_type: optional string or null`

      - `FederatedIdentityActor object`

        A federated external workload authenticated via a verified OIDC token.

        Carries the verified issuer, subject, and audience claims from the
        presented JWT.

        - `type: optional "federated_identity_actor"`

          default: federated_identity_actor

        - `issuer: string`

        - `subject: string`

        - `audience: optional array of string`

        - `ip_address: optional string or null`

        - `user_agent: optional string or null`

      - `FederatedActor object`

        An external identity asserted by a trusted provider — a cloud-provider
        gateway or a customer-registered federation issuer — acting without an
        Anthropic-provisioned account or service account.

        - `type: optional "federated_actor"`

          default: federated_actor

        - `provider: Aws or Azure or Gcp or Oidc`

          - `Aws object`

            Asserting party: the AWS account the organization is bound to.

            - `type: optional "aws"`

              default: aws

            - `account_id: string`

            - `signed_principal: string`

              The AWS-signed ARN of the IAM principal that requested the token.

          - `Azure object`

            Asserting party: the Azure subscription the organization is bound to.

            - `type: optional "azure"`

              default: azure

            - `subscription_id: string`

          - `Gcp object`

            Asserting party: the GCP project the organization is bound to.

            - `type: optional "gcp"`

              default: gcp

            - `project_number: string`

          - `Oidc object`

            Asserting party: a customer-registered OIDC federation issuer.

            - `type: optional "oidc"`

              default: oidc

            - `issuer: optional string or null`

              The federation issuer's URL. Null when the presented credential failed verification.

        - `ip_address: optional string or null`

        - `subject: optional string or null`

          The provider's verified identifier for the caller; its form depends on the provider.

        - `user_agent: optional string or null`

      - `AttestedDeviceActor object`

        An attested mobile device authenticated via Apple App Attest.

        - `type: optional "attested_device_actor"`

          default: attested_device_actor

        - `external_client_id: string`

        - `kid_hash: string`

        - `ip_address: optional string or null`

        - `user_agent: optional string or null`

    - `runner_id: string`

      The runner that was removed, e.g. "ccrunner_01HX...".

    - `id: optional string`

      Unique identifier for the activity e.g. 'activity_abcd1234'

    - `created_at: optional string`

      When this activity occurred.

      format: date-time

    - `organization_id: optional string or null`

      Organization ID this activity is associated with

    - `organization_uuid: optional string or null`

      Organization UUID where the activity occurred. Null when the activity is not tied to an organization (for example, login and logout events or calls to the Compliance API).

    - `runner_pool_id: optional string or null`

      The pool the runner was removed from, e.g. "ccpool_01HX...".

  - `ClaudeCodeRunnerPoolCreated object`

    A self-hosted runner pool for Claude Code was created.

    - `type: optional "claude_code_runner_pool_created"`

      default: claude_code_runner_pool_created

    - `actor: APIActor or UserActor or UnauthenticatedUserActor or 9 more`

      - `APIActor object`

        - `type: optional "api_actor"`

          default: api_actor

        - `api_key_id: string`

        - `ip_address: string`

        - `user_agent: string`

      - `UserActor object`

        - `type: optional "user_actor"`

          default: user_actor

        - `email_address: string`

          format: email

        - `ip_address: string`

        - `user_agent: string`

        - `user_id: string`

      - `UnauthenticatedUserActor object`

        - `type: optional "unauthenticated_user_actor"`

          default: unauthenticated_user_actor

        - `ip_address: string`

        - `user_agent: string`

        - `unauthenticated_email_address: optional string or null`

          format: email

      - `AnthropicActor object`

        - `type: optional "anthropic_actor"`

          default: anthropic_actor

        - `email_address: optional string or null`

          format: email

      - `SystemActor object`

        Automated background processing performed by Anthropic systems, acting
        without a user or customer credential.

        - `type: optional "system_actor"`

          default: system_actor

        - `service: optional string or null`

          Name of the automated process that performed the action, when known.

      - `AgentActor object`

        An agent acting under its own identity rather than a user's.

        - `type: optional "agent_actor"`

          default: agent_actor

        - `agent_id: string`

          The agent's ID, such as "cagt_01HX...".

      - `AdminAPIKeyActor object`

        - `type: optional "admin_api_key_actor"`

          default: admin_api_key_actor

        - `admin_api_key_id: string`

        - `ip_address: string`

        - `user_agent: string`

      - `ServiceAccountActor object`

        - `type: optional "service_account_actor"`

          default: service_account_actor

        - `ip_address: string`

        - `service_account_id: string`

        - `user_agent: string`

      - `ScimDirectorySyncActor object`

        - `type: optional "scim_directory_sync_actor"`

          default: scim_directory_sync_actor

        - `directory_id: string`

        - `workos_event_id: string`

        - `idp_connection_type: optional string or null`

      - `FederatedIdentityActor object`

        A federated external workload authenticated via a verified OIDC token.

        Carries the verified issuer, subject, and audience claims from the
        presented JWT.

        - `type: optional "federated_identity_actor"`

          default: federated_identity_actor

        - `issuer: string`

        - `subject: string`

        - `audience: optional array of string`

        - `ip_address: optional string or null`

        - `user_agent: optional string or null`

      - `FederatedActor object`

        An external identity asserted by a trusted provider — a cloud-provider
        gateway or a customer-registered federation issuer — acting without an
        Anthropic-provisioned account or service account.

        - `type: optional "federated_actor"`

          default: federated_actor

        - `provider: Aws or Azure or Gcp or Oidc`

          - `Aws object`

            Asserting party: the AWS account the organization is bound to.

            - `type: optional "aws"`

              default: aws

            - `account_id: string`

            - `signed_principal: string`

              The AWS-signed ARN of the IAM principal that requested the token.

          - `Azure object`

            Asserting party: the Azure subscription the organization is bound to.

            - `type: optional "azure"`

              default: azure

            - `subscription_id: string`

          - `Gcp object`

            Asserting party: the GCP project the organization is bound to.

            - `type: optional "gcp"`

              default: gcp

            - `project_number: string`

          - `Oidc object`

            Asserting party: a customer-registered OIDC federation issuer.

            - `type: optional "oidc"`

              default: oidc

            - `issuer: optional string or null`

              The federation issuer's URL. Null when the presented credential failed verification.

        - `ip_address: optional string or null`

        - `subject: optional string or null`

          The provider's verified identifier for the caller; its form depends on the provider.

        - `user_agent: optional string or null`

      - `AttestedDeviceActor object`

        An attested mobile device authenticated via Apple App Attest.

        - `type: optional "attested_device_actor"`

          default: attested_device_actor

        - `external_client_id: string`

        - `kid_hash: string`

        - `ip_address: optional string or null`

        - `user_agent: optional string or null`

    - `display_name: string`

      The display name the pool was created with.

    - `runner_pool_id: string`

      The runner pool that was created, e.g. "ccpool_01HX...".

    - `id: optional string`

      Unique identifier for the activity e.g. 'activity_abcd1234'

    - `created_at: optional string`

      When this activity occurred.

      format: date-time

    - `organization_id: optional string or null`

      Organization ID this activity is associated with

    - `organization_uuid: optional string or null`

      Organization UUID where the activity occurred. Null when the activity is not tied to an organization (for example, login and logout events or calls to the Compliance API).

  - `ClaudeCodeRunnerPoolDeleted object`

    A self-hosted runner pool was deleted.

    - `type: optional "claude_code_runner_pool_deleted"`

      default: claude_code_runner_pool_deleted

    - `actor: APIActor or UserActor or UnauthenticatedUserActor or 9 more`

      - `APIActor object`

        - `type: optional "api_actor"`

          default: api_actor

        - `api_key_id: string`

        - `ip_address: string`

        - `user_agent: string`

      - `UserActor object`

        - `type: optional "user_actor"`

          default: user_actor

        - `email_address: string`

          format: email

        - `ip_address: string`

        - `user_agent: string`

        - `user_id: string`

      - `UnauthenticatedUserActor object`

        - `type: optional "unauthenticated_user_actor"`

          default: unauthenticated_user_actor

        - `ip_address: string`

        - `user_agent: string`

        - `unauthenticated_email_address: optional string or null`

          format: email

      - `AnthropicActor object`

        - `type: optional "anthropic_actor"`

          default: anthropic_actor

        - `email_address: optional string or null`

          format: email

      - `SystemActor object`

        Automated background processing performed by Anthropic systems, acting
        without a user or customer credential.

        - `type: optional "system_actor"`

          default: system_actor

        - `service: optional string or null`

          Name of the automated process that performed the action, when known.

      - `AgentActor object`

        An agent acting under its own identity rather than a user's.

        - `type: optional "agent_actor"`

          default: agent_actor

        - `agent_id: string`

          The agent's ID, such as "cagt_01HX...".

      - `AdminAPIKeyActor object`

        - `type: optional "admin_api_key_actor"`

          default: admin_api_key_actor

        - `admin_api_key_id: string`

        - `ip_address: string`

        - `user_agent: string`

      - `ServiceAccountActor object`

        - `type: optional "service_account_actor"`

          default: service_account_actor

        - `ip_address: string`

        - `service_account_id: string`

        - `user_agent: string`

      - `ScimDirectorySyncActor object`

        - `type: optional "scim_directory_sync_actor"`

          default: scim_directory_sync_actor

        - `directory_id: string`

        - `workos_event_id: string`

        - `idp_connection_type: optional string or null`

      - `FederatedIdentityActor object`

        A federated external workload authenticated via a verified OIDC token.

        Carries the verified issuer, subject, and audience claims from the
        presented JWT.

        - `type: optional "federated_identity_actor"`

          default: federated_identity_actor

        - `issuer: string`

        - `subject: string`

        - `audience: optional array of string`

        - `ip_address: optional string or null`

        - `user_agent: optional string or null`

      - `FederatedActor object`

        An external identity asserted by a trusted provider — a cloud-provider
        gateway or a customer-registered federation issuer — acting without an
        Anthropic-provisioned account or service account.

        - `type: optional "federated_actor"`

          default: federated_actor

        - `provider: Aws or Azure or Gcp or Oidc`

          - `Aws object`

            Asserting party: the AWS account the organization is bound to.

            - `type: optional "aws"`

              default: aws

            - `account_id: string`

            - `signed_principal: string`

              The AWS-signed ARN of the IAM principal that requested the token.

          - `Azure object`

            Asserting party: the Azure subscription the organization is bound to.

            - `type: optional "azure"`

              default: azure

            - `subscription_id: string`

          - `Gcp object`

            Asserting party: the GCP project the organization is bound to.

            - `type: optional "gcp"`

              default: gcp

            - `project_number: string`

          - `Oidc object`

            Asserting party: a customer-registered OIDC federation issuer.

            - `type: optional "oidc"`

              default: oidc

            - `issuer: optional string or null`

              The federation issuer's URL. Null when the presented credential failed verification.

        - `ip_address: optional string or null`

        - `subject: optional string or null`

          The provider's verified identifier for the caller; its form depends on the provider.

        - `user_agent: optional string or null`

      - `AttestedDeviceActor object`

        An attested mobile device authenticated via Apple App Attest.

        - `type: optional "attested_device_actor"`

          default: attested_device_actor

        - `external_client_id: string`

        - `kid_hash: string`

        - `ip_address: optional string or null`

        - `user_agent: optional string or null`

    - `runner_pool_id: string`

      The runner pool that was deleted, e.g. "ccpool_01HX...".

    - `id: optional string`

      Unique identifier for the activity e.g. 'activity_abcd1234'

    - `created_at: optional string`

      When this activity occurred.

      format: date-time

    - `display_name: optional string or null`

      The pool's display name at deletion time.

    - `organization_id: optional string or null`

      Organization ID this activity is associated with

    - `organization_uuid: optional string or null`

      Organization UUID where the activity occurred. Null when the activity is not tied to an organization (for example, login and logout events or calls to the Compliance API).

  - `ClaudeCodeRunnerPoolProxyKeyMinted object`

    An administrator minted an agent proxy key for a self-hosted runner pool: a key a customer-run agent proxy trades for short-lived proxy tokens. It cannot register runners. The key itself is never recorded.

    - `type: optional "claude_code_runner_pool_proxy_key_minted"`

      default: claude_code_runner_pool_proxy_key_minted

    - `actor: APIActor or UserActor or UnauthenticatedUserActor or 9 more`

      - `APIActor object`

        - `type: optional "api_actor"`

          default: api_actor

        - `api_key_id: string`

        - `ip_address: string`

        - `user_agent: string`

      - `UserActor object`

        - `type: optional "user_actor"`

          default: user_actor

        - `email_address: string`

          format: email

        - `ip_address: string`

        - `user_agent: string`

        - `user_id: string`

      - `UnauthenticatedUserActor object`

        - `type: optional "unauthenticated_user_actor"`

          default: unauthenticated_user_actor

        - `ip_address: string`

        - `user_agent: string`

        - `unauthenticated_email_address: optional string or null`

          format: email

      - `AnthropicActor object`

        - `type: optional "anthropic_actor"`

          default: anthropic_actor

        - `email_address: optional string or null`

          format: email

      - `SystemActor object`

        Automated background processing performed by Anthropic systems, acting
        without a user or customer credential.

        - `type: optional "system_actor"`

          default: system_actor

        - `service: optional string or null`

          Name of the automated process that performed the action, when known.

      - `AgentActor object`

        An agent acting under its own identity rather than a user's.

        - `type: optional "agent_actor"`

          default: agent_actor

        - `agent_id: string`

          The agent's ID, such as "cagt_01HX...".

      - `AdminAPIKeyActor object`

        - `type: optional "admin_api_key_actor"`

          default: admin_api_key_actor

        - `admin_api_key_id: string`

        - `ip_address: string`

        - `user_agent: string`

      - `ServiceAccountActor object`

        - `type: optional "service_account_actor"`

          default: service_account_actor

        - `ip_address: string`

        - `service_account_id: string`

        - `user_agent: string`

      - `ScimDirectorySyncActor object`

        - `type: optional "scim_directory_sync_actor"`

          default: scim_directory_sync_actor

        - `directory_id: string`

        - `workos_event_id: string`

        - `idp_connection_type: optional string or null`

      - `FederatedIdentityActor object`

        A federated external workload authenticated via a verified OIDC token.

        Carries the verified issuer, subject, and audience claims from the
        presented JWT.

        - `type: optional "federated_identity_actor"`

          default: federated_identity_actor

        - `issuer: string`

        - `subject: string`

        - `audience: optional array of string`

        - `ip_address: optional string or null`

        - `user_agent: optional string or null`

      - `FederatedActor object`

        An external identity asserted by a trusted provider — a cloud-provider
        gateway or a customer-registered federation issuer — acting without an
        Anthropic-provisioned account or service account.

        - `type: optional "federated_actor"`

          default: federated_actor

        - `provider: Aws or Azure or Gcp or Oidc`

          - `Aws object`

            Asserting party: the AWS account the organization is bound to.

            - `type: optional "aws"`

              default: aws

            - `account_id: string`

            - `signed_principal: string`

              The AWS-signed ARN of the IAM principal that requested the token.

          - `Azure object`

            Asserting party: the Azure subscription the organization is bound to.

            - `type: optional "azure"`

              default: azure

            - `subscription_id: string`

          - `Gcp object`

            Asserting party: the GCP project the organization is bound to.

            - `type: optional "gcp"`

              default: gcp

            - `project_number: string`

          - `Oidc object`

            Asserting party: a customer-registered OIDC federation issuer.

            - `type: optional "oidc"`

              default: oidc

            - `issuer: optional string or null`

              The federation issuer's URL. Null when the presented credential failed verification.

        - `ip_address: optional string or null`

        - `subject: optional string or null`

          The provider's verified identifier for the caller; its form depends on the provider.

        - `user_agent: optional string or null`

      - `AttestedDeviceActor object`

        An attested mobile device authenticated via Apple App Attest.

        - `type: optional "attested_device_actor"`

          default: attested_device_actor

        - `external_client_id: string`

        - `kid_hash: string`

        - `ip_address: optional string or null`

        - `user_agent: optional string or null`

    - `jti: string`

      The minted key's unique identifier (its JWT `jti` claim), usable to revoke that key later.

    - `runner_pool_id: string`

      The runner pool the key was minted for, e.g. "ccpool_01HX...".

    - `id: optional string`

      Unique identifier for the activity e.g. 'activity_abcd1234'

    - `created_at: optional string`

      When this activity occurred.

      format: date-time

    - `expires_at: optional string or null`

      When the minted key expires.

      format: date-time

    - `organization_id: optional string or null`

      Organization ID this activity is associated with

    - `organization_uuid: optional string or null`

      Organization UUID where the activity occurred. Null when the activity is not tied to an organization (for example, login and logout events or calls to the Compliance API).

  - `ClaudeCodeRunnerPoolSecretMinted object`

    A registration key for a self-hosted runner pool was minted. Runners present this key to join the pool. The key itself is never recorded.

    - `type: optional "claude_code_runner_pool_secret_minted"`

      default: claude_code_runner_pool_secret_minted

    - `actor: APIActor or UserActor or UnauthenticatedUserActor or 9 more`

      - `APIActor object`

        - `type: optional "api_actor"`

          default: api_actor

        - `api_key_id: string`

        - `ip_address: string`

        - `user_agent: string`

      - `UserActor object`

        - `type: optional "user_actor"`

          default: user_actor

        - `email_address: string`

          format: email

        - `ip_address: string`

        - `user_agent: string`

        - `user_id: string`

      - `UnauthenticatedUserActor object`

        - `type: optional "unauthenticated_user_actor"`

          default: unauthenticated_user_actor

        - `ip_address: string`

        - `user_agent: string`

        - `unauthenticated_email_address: optional string or null`

          format: email

      - `AnthropicActor object`

        - `type: optional "anthropic_actor"`

          default: anthropic_actor

        - `email_address: optional string or null`

          format: email

      - `SystemActor object`

        Automated background processing performed by Anthropic systems, acting
        without a user or customer credential.

        - `type: optional "system_actor"`

          default: system_actor

        - `service: optional string or null`

          Name of the automated process that performed the action, when known.

      - `AgentActor object`

        An agent acting under its own identity rather than a user's.

        - `type: optional "agent_actor"`

          default: agent_actor

        - `agent_id: string`

          The agent's ID, such as "cagt_01HX...".

      - `AdminAPIKeyActor object`

        - `type: optional "admin_api_key_actor"`

          default: admin_api_key_actor

        - `admin_api_key_id: string`

        - `ip_address: string`

        - `user_agent: string`

      - `ServiceAccountActor object`

        - `type: optional "service_account_actor"`

          default: service_account_actor

        - `ip_address: string`

        - `service_account_id: string`

        - `user_agent: string`

      - `ScimDirectorySyncActor object`

        - `type: optional "scim_directory_sync_actor"`

          default: scim_directory_sync_actor

        - `directory_id: string`

        - `workos_event_id: string`

        - `idp_connection_type: optional string or null`

      - `FederatedIdentityActor object`

        A federated external workload authenticated via a verified OIDC token.

        Carries the verified issuer, subject, and audience claims from the
        presented JWT.

        - `type: optional "federated_identity_actor"`

          default: federated_identity_actor

        - `issuer: string`

        - `subject: string`

        - `audience: optional array of string`

        - `ip_address: optional string or null`

        - `user_agent: optional string or null`

      - `FederatedActor object`

        An external identity asserted by a trusted provider — a cloud-provider
        gateway or a customer-registered federation issuer — acting without an
        Anthropic-provisioned account or service account.

        - `type: optional "federated_actor"`

          default: federated_actor

        - `provider: Aws or Azure or Gcp or Oidc`

          - `Aws object`

            Asserting party: the AWS account the organization is bound to.

            - `type: optional "aws"`

              default: aws

            - `account_id: string`

            - `signed_principal: string`

              The AWS-signed ARN of the IAM principal that requested the token.

          - `Azure object`

            Asserting party: the Azure subscription the organization is bound to.

            - `type: optional "azure"`

              default: azure

            - `subscription_id: string`

          - `Gcp object`

            Asserting party: the GCP project the organization is bound to.

            - `type: optional "gcp"`

              default: gcp

            - `project_number: string`

          - `Oidc object`

            Asserting party: a customer-registered OIDC federation issuer.

            - `type: optional "oidc"`

              default: oidc

            - `issuer: optional string or null`

              The federation issuer's URL. Null when the presented credential failed verification.

        - `ip_address: optional string or null`

        - `subject: optional string or null`

          The provider's verified identifier for the caller; its form depends on the provider.

        - `user_agent: optional string or null`

      - `AttestedDeviceActor object`

        An attested mobile device authenticated via Apple App Attest.

        - `type: optional "attested_device_actor"`

          default: attested_device_actor

        - `external_client_id: string`

        - `kid_hash: string`

        - `ip_address: optional string or null`

        - `user_agent: optional string or null`

    - `jti: string`

      The minted key's unique identifier (its JWT `jti` claim), usable to revoke that key later.

    - `runner_pool_id: string`

      The runner pool the key was minted for, e.g. "ccpool_01HX...".

    - `id: optional string`

      Unique identifier for the activity e.g. 'activity_abcd1234'

    - `created_at: optional string`

      When this activity occurred.

      format: date-time

    - `expires_at: optional string or null`

      When the minted key expires.

      format: date-time

    - `label: optional string or null`

      The label the key was minted with. The key minted automatically when a pool is created carries the label "Initial key".

    - `organization_id: optional string or null`

      Organization ID this activity is associated with

    - `organization_uuid: optional string or null`

      Organization UUID where the activity occurred. Null when the activity is not tied to an organization (for example, login and logout events or calls to the Compliance API).

  - `ClaudeCodeRunnerPoolSessionQueueUpdated object`

    An admin changed a session's position in its self-hosted runner pool's queue: requeued it onto a different runner, dismissed it from the queue, or re-admitted it for another runner provisioning attempt.

    - `type: optional "claude_code_runner_pool_session_queue_updated"`

      default: claude_code_runner_pool_session_queue_updated

    - `action: "dismissed" or "provisioning_retried" or "requeued" or "unspecified"`

      What changed about the session's queue state.

      - `"dismissed"`

      - `"provisioning_retried"`

      - `"requeued"`

      - `"unspecified"`

    - `actor: APIActor or UserActor or UnauthenticatedUserActor or 9 more`

      - `APIActor object`

        - `type: optional "api_actor"`

          default: api_actor

        - `api_key_id: string`

        - `ip_address: string`

        - `user_agent: string`

      - `UserActor object`

        - `type: optional "user_actor"`

          default: user_actor

        - `email_address: string`

          format: email

        - `ip_address: string`

        - `user_agent: string`

        - `user_id: string`

      - `UnauthenticatedUserActor object`

        - `type: optional "unauthenticated_user_actor"`

          default: unauthenticated_user_actor

        - `ip_address: string`

        - `user_agent: string`

        - `unauthenticated_email_address: optional string or null`

          format: email

      - `AnthropicActor object`

        - `type: optional "anthropic_actor"`

          default: anthropic_actor

        - `email_address: optional string or null`

          format: email

      - `SystemActor object`

        Automated background processing performed by Anthropic systems, acting
        without a user or customer credential.

        - `type: optional "system_actor"`

          default: system_actor

        - `service: optional string or null`

          Name of the automated process that performed the action, when known.

      - `AgentActor object`

        An agent acting under its own identity rather than a user's.

        - `type: optional "agent_actor"`

          default: agent_actor

        - `agent_id: string`

          The agent's ID, such as "cagt_01HX...".

      - `AdminAPIKeyActor object`

        - `type: optional "admin_api_key_actor"`

          default: admin_api_key_actor

        - `admin_api_key_id: string`

        - `ip_address: string`

        - `user_agent: string`

      - `ServiceAccountActor object`

        - `type: optional "service_account_actor"`

          default: service_account_actor

        - `ip_address: string`

        - `service_account_id: string`

        - `user_agent: string`

      - `ScimDirectorySyncActor object`

        - `type: optional "scim_directory_sync_actor"`

          default: scim_directory_sync_actor

        - `directory_id: string`

        - `workos_event_id: string`

        - `idp_connection_type: optional string or null`

      - `FederatedIdentityActor object`

        A federated external workload authenticated via a verified OIDC token.

        Carries the verified issuer, subject, and audience claims from the
        presented JWT.

        - `type: optional "federated_identity_actor"`

          default: federated_identity_actor

        - `issuer: string`

        - `subject: string`

        - `audience: optional array of string`

        - `ip_address: optional string or null`

        - `user_agent: optional string or null`

      - `FederatedActor object`

        An external identity asserted by a trusted provider — a cloud-provider
        gateway or a customer-registered federation issuer — acting without an
        Anthropic-provisioned account or service account.

        - `type: optional "federated_actor"`

          default: federated_actor

        - `provider: Aws or Azure or Gcp or Oidc`

          - `Aws object`

            Asserting party: the AWS account the organization is bound to.

            - `type: optional "aws"`

              default: aws

            - `account_id: string`

            - `signed_principal: string`

              The AWS-signed ARN of the IAM principal that requested the token.

          - `Azure object`

            Asserting party: the Azure subscription the organization is bound to.

            - `type: optional "azure"`

              default: azure

            - `subscription_id: string`

          - `Gcp object`

            Asserting party: the GCP project the organization is bound to.

            - `type: optional "gcp"`

              default: gcp

            - `project_number: string`

          - `Oidc object`

            Asserting party: a customer-registered OIDC federation issuer.

            - `type: optional "oidc"`

              default: oidc

            - `issuer: optional string or null`

              The federation issuer's URL. Null when the presented credential failed verification.

        - `ip_address: optional string or null`

        - `subject: optional string or null`

          The provider's verified identifier for the caller; its form depends on the provider.

        - `user_agent: optional string or null`

      - `AttestedDeviceActor object`

        An attested mobile device authenticated via Apple App Attest.

        - `type: optional "attested_device_actor"`

          default: attested_device_actor

        - `external_client_id: string`

        - `kid_hash: string`

        - `ip_address: optional string or null`

        - `user_agent: optional string or null`

    - `session_id: string`

      The session whose queue state changed, e.g. "cse_01HX...".

    - `id: optional string`

      Unique identifier for the activity e.g. 'activity_abcd1234'

    - `created_at: optional string`

      When this activity occurred.

      format: date-time

    - `excluded_runner_id: optional string or null`

      The runner the session was moved off, when action is "requeued", e.g. "ccrunner_01HX...".

    - `organization_id: optional string or null`

      Organization ID this activity is associated with

    - `organization_uuid: optional string or null`

      Organization UUID where the activity occurred. Null when the activity is not tied to an organization (for example, login and logout events or calls to the Compliance API).

    - `runner_pool_id: optional string or null`

      The runner pool whose queue the session is in, when known, e.g. "ccpool_01HX...".

  - `ClaudeCodeRunnerPoolUpdated object`

    A self-hosted runner pool's settings were updated.

    - `type: optional "claude_code_runner_pool_updated"`

      default: claude_code_runner_pool_updated

    - `actor: APIActor or UserActor or UnauthenticatedUserActor or 9 more`

      - `APIActor object`

        - `type: optional "api_actor"`

          default: api_actor

        - `api_key_id: string`

        - `ip_address: string`

        - `user_agent: string`

      - `UserActor object`

        - `type: optional "user_actor"`

          default: user_actor

        - `email_address: string`

          format: email

        - `ip_address: string`

        - `user_agent: string`

        - `user_id: string`

      - `UnauthenticatedUserActor object`

        - `type: optional "unauthenticated_user_actor"`

          default: unauthenticated_user_actor

        - `ip_address: string`

        - `user_agent: string`

        - `unauthenticated_email_address: optional string or null`

          format: email

      - `AnthropicActor object`

        - `type: optional "anthropic_actor"`

          default: anthropic_actor

        - `email_address: optional string or null`

          format: email

      - `SystemActor object`

        Automated background processing performed by Anthropic systems, acting
        without a user or customer credential.

        - `type: optional "system_actor"`

          default: system_actor

        - `service: optional string or null`

          Name of the automated process that performed the action, when known.

      - `AgentActor object`

        An agent acting under its own identity rather than a user's.

        - `type: optional "agent_actor"`

          default: agent_actor

        - `agent_id: string`

          The agent's ID, such as "cagt_01HX...".

      - `AdminAPIKeyActor object`

        - `type: optional "admin_api_key_actor"`

          default: admin_api_key_actor

        - `admin_api_key_id: string`

        - `ip_address: string`

        - `user_agent: string`

      - `ServiceAccountActor object`

        - `type: optional "service_account_actor"`

          default: service_account_actor

        - `ip_address: string`

        - `service_account_id: string`

        - `user_agent: string`

      - `ScimDirectorySyncActor object`

        - `type: optional "scim_directory_sync_actor"`

          default: scim_directory_sync_actor

        - `directory_id: string`

        - `workos_event_id: string`

        - `idp_connection_type: optional string or null`

      - `FederatedIdentityActor object`

        A federated external workload authenticated via a verified OIDC token.

        Carries the verified issuer, subject, and audience claims from the
        presented JWT.

        - `type: optional "federated_identity_actor"`

          default: federated_identity_actor

        - `issuer: string`

        - `subject: string`

        - `audience: optional array of string`

        - `ip_address: optional string or null`

        - `user_agent: optional string or null`

      - `FederatedActor object`

        An external identity asserted by a trusted provider — a cloud-provider
        gateway or a customer-registered federation issuer — acting without an
        Anthropic-provisioned account or service account.

        - `type: optional "federated_actor"`

          default: federated_actor

        - `provider: Aws or Azure or Gcp or Oidc`

          - `Aws object`

            Asserting party: the AWS account the organization is bound to.

            - `type: optional "aws"`

              default: aws

            - `account_id: string`

            - `signed_principal: string`

              The AWS-signed ARN of the IAM principal that requested the token.

          - `Azure object`

            Asserting party: the Azure subscription the organization is bound to.

            - `type: optional "azure"`

              default: azure

            - `subscription_id: string`

          - `Gcp object`

            Asserting party: the GCP project the organization is bound to.

            - `type: optional "gcp"`

              default: gcp

            - `project_number: string`

          - `Oidc object`

            Asserting party: a customer-registered OIDC federation issuer.

            - `type: optional "oidc"`

              default: oidc

            - `issuer: optional string or null`

              The federation issuer's URL. Null when the presented credential failed verification.

        - `ip_address: optional string or null`

        - `subject: optional string or null`

          The provider's verified identifier for the caller; its form depends on the provider.

        - `user_agent: optional string or null`

      - `AttestedDeviceActor object`

        An attested mobile device authenticated via Apple App Attest.

        - `type: optional "attested_device_actor"`

          default: attested_device_actor

        - `external_client_id: string`

        - `kid_hash: string`

        - `ip_address: optional string or null`

        - `user_agent: optional string or null`

    - `display_name: string`

      The pool's display name after the update.

    - `runner_pool_id: string`

      The runner pool that was updated, e.g. "ccpool_01HX...".

    - `id: optional string`

      Unique identifier for the activity e.g. 'activity_abcd1234'

    - `created_at: optional string`

      When this activity occurred.

      format: date-time

    - `organization_id: optional string or null`

      Organization ID this activity is associated with

    - `organization_uuid: optional string or null`

      Organization UUID where the activity occurred. Null when the activity is not tied to an organization (for example, login and logout events or calls to the Compliance API).

    - `previous_display_name: optional string or null`

      The pool's display name before the update. Absent when the name was unchanged or the previous value was unavailable.

  - `ClaudeCodeSecurityCenterConfigUpdated object`

    Claude Code Security Center scanning was enabled/disabled for an org.

    - `type: optional "claude_code_security_center_config_updated"`

      default: claude_code_security_center_config_updated

    - `actor: APIActor or UserActor or UnauthenticatedUserActor or 9 more`

      - `APIActor object`

        - `type: optional "api_actor"`

          default: api_actor

        - `api_key_id: string`

        - `ip_address: string`

        - `user_agent: string`

      - `UserActor object`

        - `type: optional "user_actor"`

          default: user_actor

        - `email_address: string`

          format: email

        - `ip_address: string`

        - `user_agent: string`

        - `user_id: string`

      - `UnauthenticatedUserActor object`

        - `type: optional "unauthenticated_user_actor"`

          default: unauthenticated_user_actor

        - `ip_address: string`

        - `user_agent: string`

        - `unauthenticated_email_address: optional string or null`

          format: email

      - `AnthropicActor object`

        - `type: optional "anthropic_actor"`

          default: anthropic_actor

        - `email_address: optional string or null`

          format: email

      - `SystemActor object`

        Automated background processing performed by Anthropic systems, acting
        without a user or customer credential.

        - `type: optional "system_actor"`

          default: system_actor

        - `service: optional string or null`

          Name of the automated process that performed the action, when known.

      - `AgentActor object`

        An agent acting under its own identity rather than a user's.

        - `type: optional "agent_actor"`

          default: agent_actor

        - `agent_id: string`

          The agent's ID, such as "cagt_01HX...".

      - `AdminAPIKeyActor object`

        - `type: optional "admin_api_key_actor"`

          default: admin_api_key_actor

        - `admin_api_key_id: string`

        - `ip_address: string`

        - `user_agent: string`

      - `ServiceAccountActor object`

        - `type: optional "service_account_actor"`

          default: service_account_actor

        - `ip_address: string`

        - `service_account_id: string`

        - `user_agent: string`

      - `ScimDirectorySyncActor object`

        - `type: optional "scim_directory_sync_actor"`

          default: scim_directory_sync_actor

        - `directory_id: string`

        - `workos_event_id: string`

        - `idp_connection_type: optional string or null`

      - `FederatedIdentityActor object`

        A federated external workload authenticated via a verified OIDC token.

        Carries the verified issuer, subject, and audience claims from the
        presented JWT.

        - `type: optional "federated_identity_actor"`

          default: federated_identity_actor

        - `issuer: string`

        - `subject: string`

        - `audience: optional array of string`

        - `ip_address: optional string or null`

        - `user_agent: optional string or null`

      - `FederatedActor object`

        An external identity asserted by a trusted provider — a cloud-provider
        gateway or a customer-registered federation issuer — acting without an
        Anthropic-provisioned account or service account.

        - `type: optional "federated_actor"`

          default: federated_actor

        - `provider: Aws or Azure or Gcp or Oidc`

          - `Aws object`

            Asserting party: the AWS account the organization is bound to.

            - `type: optional "aws"`

              default: aws

            - `account_id: string`

            - `signed_principal: string`

              The AWS-signed ARN of the IAM principal that requested the token.

          - `Azure object`

            Asserting party: the Azure subscription the organization is bound to.

            - `type: optional "azure"`

              default: azure

            - `subscription_id: string`

          - `Gcp object`

            Asserting party: the GCP project the organization is bound to.

            - `type: optional "gcp"`

              default: gcp

            - `project_number: string`

          - `Oidc object`

            Asserting party: a customer-registered OIDC federation issuer.

            - `type: optional "oidc"`

              default: oidc

            - `issuer: optional string or null`

              The federation issuer's URL. Null when the presented credential failed verification.

        - `ip_address: optional string or null`

        - `subject: optional string or null`

          The provider's verified identifier for the caller; its form depends on the provider.

        - `user_agent: optional string or null`

      - `AttestedDeviceActor object`

        An attested mobile device authenticated via Apple App Attest.

        - `type: optional "attested_device_actor"`

          default: attested_device_actor

        - `external_client_id: string`

        - `kid_hash: string`

        - `ip_address: optional string or null`

        - `user_agent: optional string or null`

    - `enabled: boolean`

      Whether Security Center is now enabled

    - `id: optional string`

      Unique identifier for the activity e.g. 'activity_abcd1234'

    - `created_at: optional string`

      When this activity occurred.

      format: date-time

    - `environment_id: optional string or null`

      Environment used for security scanning

    - `organization_id: optional string or null`

      Organization ID this activity is associated with

    - `organization_uuid: optional string or null`

      Organization UUID where the activity occurred. Null when the activity is not tied to an organization (for example, login and logout events or calls to the Compliance API).

  - `ClaudeCodeSecurityScanCancelled object`

    In-flight Claude Code Security scans were cancelled for a project.

    - `type: optional "claude_code_security_scan_cancelled"`

      default: claude_code_security_scan_cancelled

    - `actor: APIActor or UserActor or UnauthenticatedUserActor or 9 more`

      - `APIActor object`

        - `type: optional "api_actor"`

          default: api_actor

        - `api_key_id: string`

        - `ip_address: string`

        - `user_agent: string`

      - `UserActor object`

        - `type: optional "user_actor"`

          default: user_actor

        - `email_address: string`

          format: email

        - `ip_address: string`

        - `user_agent: string`

        - `user_id: string`

      - `UnauthenticatedUserActor object`

        - `type: optional "unauthenticated_user_actor"`

          default: unauthenticated_user_actor

        - `ip_address: string`

        - `user_agent: string`

        - `unauthenticated_email_address: optional string or null`

          format: email

      - `AnthropicActor object`

        - `type: optional "anthropic_actor"`

          default: anthropic_actor

        - `email_address: optional string or null`

          format: email

      - `SystemActor object`

        Automated background processing performed by Anthropic systems, acting
        without a user or customer credential.

        - `type: optional "system_actor"`

          default: system_actor

        - `service: optional string or null`

          Name of the automated process that performed the action, when known.

      - `AgentActor object`

        An agent acting under its own identity rather than a user's.

        - `type: optional "agent_actor"`

          default: agent_actor

        - `agent_id: string`

          The agent's ID, such as "cagt_01HX...".

      - `AdminAPIKeyActor object`

        - `type: optional "admin_api_key_actor"`

          default: admin_api_key_actor

        - `admin_api_key_id: string`

        - `ip_address: string`

        - `user_agent: string`

      - `ServiceAccountActor object`

        - `type: optional "service_account_actor"`

          default: service_account_actor

        - `ip_address: string`

        - `service_account_id: string`

        - `user_agent: string`

      - `ScimDirectorySyncActor object`

        - `type: optional "scim_directory_sync_actor"`

          default: scim_directory_sync_actor

        - `directory_id: string`

        - `workos_event_id: string`

        - `idp_connection_type: optional string or null`

      - `FederatedIdentityActor object`

        A federated external workload authenticated via a verified OIDC token.

        Carries the verified issuer, subject, and audience claims from the
        presented JWT.

        - `type: optional "federated_identity_actor"`

          default: federated_identity_actor

        - `issuer: string`

        - `subject: string`

        - `audience: optional array of string`

        - `ip_address: optional string or null`

        - `user_agent: optional string or null`

      - `FederatedActor object`

        An external identity asserted by a trusted provider — a cloud-provider
        gateway or a customer-registered federation issuer — acting without an
        Anthropic-provisioned account or service account.

        - `type: optional "federated_actor"`

          default: federated_actor

        - `provider: Aws or Azure or Gcp or Oidc`

          - `Aws object`

            Asserting party: the AWS account the organization is bound to.

            - `type: optional "aws"`

              default: aws

            - `account_id: string`

            - `signed_principal: string`

              The AWS-signed ARN of the IAM principal that requested the token.

          - `Azure object`

            Asserting party: the Azure subscription the organization is bound to.

            - `type: optional "azure"`

              default: azure

            - `subscription_id: string`

          - `Gcp object`

            Asserting party: the GCP project the organization is bound to.

            - `type: optional "gcp"`

              default: gcp

            - `project_number: string`

          - `Oidc object`

            Asserting party: a customer-registered OIDC federation issuer.

            - `type: optional "oidc"`

              default: oidc

            - `issuer: optional string or null`

              The federation issuer's URL. Null when the presented credential failed verification.

        - `ip_address: optional string or null`

        - `subject: optional string or null`

          The provider's verified identifier for the caller; its form depends on the provider.

        - `user_agent: optional string or null`

      - `AttestedDeviceActor object`

        An attested mobile device authenticated via Apple App Attest.

        - `type: optional "attested_device_actor"`

          default: attested_device_actor

        - `external_client_id: string`

        - `kid_hash: string`

        - `ip_address: optional string or null`

        - `user_agent: optional string or null`

    - `scan_project_id: string`

      Tagged ID of the scan project

    - `scans_cancelled: number`

    - `id: optional string`

      Unique identifier for the activity e.g. 'activity_abcd1234'

    - `created_at: optional string`

      When this activity occurred.

      format: date-time

    - `organization_id: optional string or null`

      Organization ID this activity is associated with

    - `organization_uuid: optional string or null`

      Organization UUID where the activity occurred. Null when the activity is not tied to an organization (for example, login and logout events or calls to the Compliance API).

  - `ClaudeCodeSecurityScanCreated object`

    A Claude Code Security scan was started.

    - `type: optional "claude_code_security_scan_created"`

      default: claude_code_security_scan_created

    - `actor: APIActor or UserActor or UnauthenticatedUserActor or 9 more`

      - `APIActor object`

        - `type: optional "api_actor"`

          default: api_actor

        - `api_key_id: string`

        - `ip_address: string`

        - `user_agent: string`

      - `UserActor object`

        - `type: optional "user_actor"`

          default: user_actor

        - `email_address: string`

          format: email

        - `ip_address: string`

        - `user_agent: string`

        - `user_id: string`

      - `UnauthenticatedUserActor object`

        - `type: optional "unauthenticated_user_actor"`

          default: unauthenticated_user_actor

        - `ip_address: string`

        - `user_agent: string`

        - `unauthenticated_email_address: optional string or null`

          format: email

      - `AnthropicActor object`

        - `type: optional "anthropic_actor"`

          default: anthropic_actor

        - `email_address: optional string or null`

          format: email

      - `SystemActor object`

        Automated background processing performed by Anthropic systems, acting
        without a user or customer credential.

        - `type: optional "system_actor"`

          default: system_actor

        - `service: optional string or null`

          Name of the automated process that performed the action, when known.

      - `AgentActor object`

        An agent acting under its own identity rather than a user's.

        - `type: optional "agent_actor"`

          default: agent_actor

        - `agent_id: string`

          The agent's ID, such as "cagt_01HX...".

      - `AdminAPIKeyActor object`

        - `type: optional "admin_api_key_actor"`

          default: admin_api_key_actor

        - `admin_api_key_id: string`

        - `ip_address: string`

        - `user_agent: string`

      - `ServiceAccountActor object`

        - `type: optional "service_account_actor"`

          default: service_account_actor

        - `ip_address: string`

        - `service_account_id: string`

        - `user_agent: string`

      - `ScimDirectorySyncActor object`

        - `type: optional "scim_directory_sync_actor"`

          default: scim_directory_sync_actor

        - `directory_id: string`

        - `workos_event_id: string`

        - `idp_connection_type: optional string or null`

      - `FederatedIdentityActor object`

        A federated external workload authenticated via a verified OIDC token.

        Carries the verified issuer, subject, and audience claims from the
        presented JWT.

        - `type: optional "federated_identity_actor"`

          default: federated_identity_actor

        - `issuer: string`

        - `subject: string`

        - `audience: optional array of string`

        - `ip_address: optional string or null`

        - `user_agent: optional string or null`

      - `FederatedActor object`

        An external identity asserted by a trusted provider — a cloud-provider
        gateway or a customer-registered federation issuer — acting without an
        Anthropic-provisioned account or service account.

        - `type: optional "federated_actor"`

          default: federated_actor

        - `provider: Aws or Azure or Gcp or Oidc`

          - `Aws object`

            Asserting party: the AWS account the organization is bound to.

            - `type: optional "aws"`

              default: aws

            - `account_id: string`

            - `signed_principal: string`

              The AWS-signed ARN of the IAM principal that requested the token.

          - `Azure object`

            Asserting party: the Azure subscription the organization is bound to.

            - `type: optional "azure"`

              default: azure

            - `subscription_id: string`

          - `Gcp object`

            Asserting party: the GCP project the organization is bound to.

            - `type: optional "gcp"`

              default: gcp

            - `project_number: string`

          - `Oidc object`

            Asserting party: a customer-registered OIDC federation issuer.

            - `type: optional "oidc"`

              default: oidc

            - `issuer: optional string or null`

              The federation issuer's URL. Null when the presented credential failed verification.

        - `ip_address: optional string or null`

        - `subject: optional string or null`

          The provider's verified identifier for the caller; its form depends on the provider.

        - `user_agent: optional string or null`

      - `AttestedDeviceActor object`

        An attested mobile device authenticated via Apple App Attest.

        - `type: optional "attested_device_actor"`

          default: attested_device_actor

        - `external_client_id: string`

        - `kid_hash: string`

        - `ip_address: optional string or null`

        - `user_agent: optional string or null`

    - `scan_id: string`

      Tagged ID of the created scan

    - `scan_project_id: string`

      Tagged ID of the scan project the scan belongs to

    - `id: optional string`

      Unique identifier for the activity e.g. 'activity_abcd1234'

    - `created_at: optional string`

      When this activity occurred.

      format: date-time

    - `organization_id: optional string or null`

      Organization ID this activity is associated with

    - `organization_uuid: optional string or null`

      Organization UUID where the activity occurred. Null when the activity is not tied to an organization (for example, login and logout events or calls to the Compliance API).

  - `ClaudeCodeSecurityScanProjectMemberUpdated object`

    A person's access to a Claude Code Security scan project was granted, changed, or revoked.

    - `type: optional "claude_code_security_scan_project_member_updated"`

      default: claude_code_security_scan_project_member_updated

    - `action: "member_added" or "member_removed" or "member_role_changed" or "unspecified"`

      Whether the member was granted access, had their role changed, or was revoked. A member who becomes the scan project's owner, as recorded by a claude_security_scan_project_ownership_transferred entry, is also recorded as "member_removed"; they keep access as the owner.

      - `"member_added"`

      - `"member_removed"`

      - `"member_role_changed"`

      - `"unspecified"`

    - `actor: APIActor or UserActor or UnauthenticatedUserActor or 9 more`

      - `APIActor object`

        - `type: optional "api_actor"`

          default: api_actor

        - `api_key_id: string`

        - `ip_address: string`

        - `user_agent: string`

      - `UserActor object`

        - `type: optional "user_actor"`

          default: user_actor

        - `email_address: string`

          format: email

        - `ip_address: string`

        - `user_agent: string`

        - `user_id: string`

      - `UnauthenticatedUserActor object`

        - `type: optional "unauthenticated_user_actor"`

          default: unauthenticated_user_actor

        - `ip_address: string`

        - `user_agent: string`

        - `unauthenticated_email_address: optional string or null`

          format: email

      - `AnthropicActor object`

        - `type: optional "anthropic_actor"`

          default: anthropic_actor

        - `email_address: optional string or null`

          format: email

      - `SystemActor object`

        Automated background processing performed by Anthropic systems, acting
        without a user or customer credential.

        - `type: optional "system_actor"`

          default: system_actor

        - `service: optional string or null`

          Name of the automated process that performed the action, when known.

      - `AgentActor object`

        An agent acting under its own identity rather than a user's.

        - `type: optional "agent_actor"`

          default: agent_actor

        - `agent_id: string`

          The agent's ID, such as "cagt_01HX...".

      - `AdminAPIKeyActor object`

        - `type: optional "admin_api_key_actor"`

          default: admin_api_key_actor

        - `admin_api_key_id: string`

        - `ip_address: string`

        - `user_agent: string`

      - `ServiceAccountActor object`

        - `type: optional "service_account_actor"`

          default: service_account_actor

        - `ip_address: string`

        - `service_account_id: string`

        - `user_agent: string`

      - `ScimDirectorySyncActor object`

        - `type: optional "scim_directory_sync_actor"`

          default: scim_directory_sync_actor

        - `directory_id: string`

        - `workos_event_id: string`

        - `idp_connection_type: optional string or null`

      - `FederatedIdentityActor object`

        A federated external workload authenticated via a verified OIDC token.

        Carries the verified issuer, subject, and audience claims from the
        presented JWT.

        - `type: optional "federated_identity_actor"`

          default: federated_identity_actor

        - `issuer: string`

        - `subject: string`

        - `audience: optional array of string`

        - `ip_address: optional string or null`

        - `user_agent: optional string or null`

      - `FederatedActor object`

        An external identity asserted by a trusted provider — a cloud-provider
        gateway or a customer-registered federation issuer — acting without an
        Anthropic-provisioned account or service account.

        - `type: optional "federated_actor"`

          default: federated_actor

        - `provider: Aws or Azure or Gcp or Oidc`

          - `Aws object`

            Asserting party: the AWS account the organization is bound to.

            - `type: optional "aws"`

              default: aws

            - `account_id: string`

            - `signed_principal: string`

              The AWS-signed ARN of the IAM principal that requested the token.

          - `Azure object`

            Asserting party: the Azure subscription the organization is bound to.

            - `type: optional "azure"`

              default: azure

            - `subscription_id: string`

          - `Gcp object`

            Asserting party: the GCP project the organization is bound to.

            - `type: optional "gcp"`

              default: gcp

            - `project_number: string`

          - `Oidc object`

            Asserting party: a customer-registered OIDC federation issuer.

            - `type: optional "oidc"`

              default: oidc

            - `issuer: optional string or null`

              The federation issuer's URL. Null when the presented credential failed verification.

        - `ip_address: optional string or null`

        - `subject: optional string or null`

          The provider's verified identifier for the caller; its form depends on the provider.

        - `user_agent: optional string or null`

      - `AttestedDeviceActor object`

        An attested mobile device authenticated via Apple App Attest.

        - `type: optional "attested_device_actor"`

          default: attested_device_actor

        - `external_client_id: string`

        - `kid_hash: string`

        - `ip_address: optional string or null`

        - `user_agent: optional string or null`

    - `member_id: string`

      Tagged ID of the member whose access changed

    - `scan_project_id: string`

      Tagged ID of the scan project

    - `id: optional string`

      Unique identifier for the activity e.g. 'activity_abcd1234'

    - `access_via: optional "member" or "organization_admin" or "organization_capability" or 3 more or null`

      How the actor was authorized to make this change: "owner" (the scan project's owner), "member" (an individually added member), "organization_share" (the project is shared with the actor's organization), "organization_admin" (an administrator of the organization's security scanning), or "organization_capability" (one of the organization's all-projects capabilities, such as "Manage all projects", which apply to every project in their workspace). Absent when no project relationship was involved (for example, an automated change); events recorded before this field was introduced omit it.

      - `"member"`

      - `"organization_admin"`

      - `"organization_capability"`

      - `"organization_share"`

      - `"owner"`

      - `"unspecified"`

    - `created_at: optional string`

      When this activity occurred.

      format: date-time

    - `organization_id: optional string or null`

      Organization ID this activity is associated with

    - `organization_uuid: optional string or null`

      Organization UUID where the activity occurred. Null when the activity is not tied to an organization (for example, login and logout events or calls to the Compliance API).

    - `role: optional string or null`

      Role granted to the member (full, view_triage, or view); omitted for revocations

  - `ClaudeCodeSecurityScanProjectUpdated object`

    A Claude Code Security scan project was archived, unarchived, created, or migrated to a new product experience, or a user paused the project's scheduled scanning, unpaused it, lifted a billing pause on it, or changed the project's settings.

    - `type: optional "claude_code_security_scan_project_updated"`

      default: claude_code_security_scan_project_updated

    - `action: "archived" or "billing_pause_lifted" or "created" or 7 more`

      The state change applied to the scan project.

      - `"archived"`

      - `"billing_pause_lifted"`

      - `"created"`

      - `"migrated"`

      - `"paused"`

      - `"resumed"`

      - `"settings_updated"`

      - `"unarchived"`

      - `"unpaused"`

      - `"unspecified"`

    - `actor: APIActor or UserActor or UnauthenticatedUserActor or 9 more`

      - `APIActor object`

        - `type: optional "api_actor"`

          default: api_actor

        - `api_key_id: string`

        - `ip_address: string`

        - `user_agent: string`

      - `UserActor object`

        - `type: optional "user_actor"`

          default: user_actor

        - `email_address: string`

          format: email

        - `ip_address: string`

        - `user_agent: string`

        - `user_id: string`

      - `UnauthenticatedUserActor object`

        - `type: optional "unauthenticated_user_actor"`

          default: unauthenticated_user_actor

        - `ip_address: string`

        - `user_agent: string`

        - `unauthenticated_email_address: optional string or null`

          format: email

      - `AnthropicActor object`

        - `type: optional "anthropic_actor"`

          default: anthropic_actor

        - `email_address: optional string or null`

          format: email

      - `SystemActor object`

        Automated background processing performed by Anthropic systems, acting
        without a user or customer credential.

        - `type: optional "system_actor"`

          default: system_actor

        - `service: optional string or null`

          Name of the automated process that performed the action, when known.

      - `AgentActor object`

        An agent acting under its own identity rather than a user's.

        - `type: optional "agent_actor"`

          default: agent_actor

        - `agent_id: string`

          The agent's ID, such as "cagt_01HX...".

      - `AdminAPIKeyActor object`

        - `type: optional "admin_api_key_actor"`

          default: admin_api_key_actor

        - `admin_api_key_id: string`

        - `ip_address: string`

        - `user_agent: string`

      - `ServiceAccountActor object`

        - `type: optional "service_account_actor"`

          default: service_account_actor

        - `ip_address: string`

        - `service_account_id: string`

        - `user_agent: string`

      - `ScimDirectorySyncActor object`

        - `type: optional "scim_directory_sync_actor"`

          default: scim_directory_sync_actor

        - `directory_id: string`

        - `workos_event_id: string`

        - `idp_connection_type: optional string or null`

      - `FederatedIdentityActor object`

        A federated external workload authenticated via a verified OIDC token.

        Carries the verified issuer, subject, and audience claims from the
        presented JWT.

        - `type: optional "federated_identity_actor"`

          default: federated_identity_actor

        - `issuer: string`

        - `subject: string`

        - `audience: optional array of string`

        - `ip_address: optional string or null`

        - `user_agent: optional string or null`

      - `FederatedActor object`

        An external identity asserted by a trusted provider — a cloud-provider
        gateway or a customer-registered federation issuer — acting without an
        Anthropic-provisioned account or service account.

        - `type: optional "federated_actor"`

          default: federated_actor

        - `provider: Aws or Azure or Gcp or Oidc`

          - `Aws object`

            Asserting party: the AWS account the organization is bound to.

            - `type: optional "aws"`

              default: aws

            - `account_id: string`

            - `signed_principal: string`

              The AWS-signed ARN of the IAM principal that requested the token.

          - `Azure object`

            Asserting party: the Azure subscription the organization is bound to.

            - `type: optional "azure"`

              default: azure

            - `subscription_id: string`

          - `Gcp object`

            Asserting party: the GCP project the organization is bound to.

            - `type: optional "gcp"`

              default: gcp

            - `project_number: string`

          - `Oidc object`

            Asserting party: a customer-registered OIDC federation issuer.

            - `type: optional "oidc"`

              default: oidc

            - `issuer: optional string or null`

              The federation issuer's URL. Null when the presented credential failed verification.

        - `ip_address: optional string or null`

        - `subject: optional string or null`

          The provider's verified identifier for the caller; its form depends on the provider.

        - `user_agent: optional string or null`

      - `AttestedDeviceActor object`

        An attested mobile device authenticated via Apple App Attest.

        - `type: optional "attested_device_actor"`

          default: attested_device_actor

        - `external_client_id: string`

        - `kid_hash: string`

        - `ip_address: optional string or null`

        - `user_agent: optional string or null`

    - `scan_project_id: string`

      Tagged ID of the scan project

    - `id: optional string`

      Unique identifier for the activity e.g. 'activity_abcd1234'

    - `access_via: optional "member" or "organization_admin" or "organization_capability" or 3 more or null`

      How the actor was authorized to make this change: "owner" (the scan project's owner), "member" (an individually added member), "organization_share" (the project is shared with the actor's organization), "organization_admin" (an administrator of the organization's security scanning), or "organization_capability" (one of the organization's all-projects capabilities, such as "Manage all projects", which apply to every project in their workspace). Absent when no project relationship was involved (the project's creation, or an automated change); events recorded before this field was introduced omit it.

      - `"member"`

      - `"organization_admin"`

      - `"organization_capability"`

      - `"organization_share"`

      - `"owner"`

      - `"unspecified"`

    - `created_at: optional string`

      When this activity occurred.

      format: date-time

    - `organization_id: optional string or null`

      Organization ID this activity is associated with

    - `organization_uuid: optional string or null`

      Organization UUID where the activity occurred. Null when the activity is not tied to an organization (for example, login and logout events or calls to the Compliance API).

    - `updated_fields: optional array of string`

      The settings that changed, e.g. "scan_effort". Empty unless the action is "settings_updated".

  - `ClaudeCodeSecurityScanProjectVisibilityUpdated object`

    A Claude Code Security scan project was shared with the organization or made private.

    - `type: optional "claude_code_security_scan_project_visibility_updated"`

      default: claude_code_security_scan_project_visibility_updated

    - `action: "shared" or "unshared" or "unspecified"`

      Whether the project was shared with the organization or made private

      - `"shared"`

      - `"unshared"`

      - `"unspecified"`

    - `actor: APIActor or UserActor or UnauthenticatedUserActor or 9 more`

      - `APIActor object`

        - `type: optional "api_actor"`

          default: api_actor

        - `api_key_id: string`

        - `ip_address: string`

        - `user_agent: string`

      - `UserActor object`

        - `type: optional "user_actor"`

          default: user_actor

        - `email_address: string`

          format: email

        - `ip_address: string`

        - `user_agent: string`

        - `user_id: string`

      - `UnauthenticatedUserActor object`

        - `type: optional "unauthenticated_user_actor"`

          default: unauthenticated_user_actor

        - `ip_address: string`

        - `user_agent: string`

        - `unauthenticated_email_address: optional string or null`

          format: email

      - `AnthropicActor object`

        - `type: optional "anthropic_actor"`

          default: anthropic_actor

        - `email_address: optional string or null`

          format: email

      - `SystemActor object`

        Automated background processing performed by Anthropic systems, acting
        without a user or customer credential.

        - `type: optional "system_actor"`

          default: system_actor

        - `service: optional string or null`

          Name of the automated process that performed the action, when known.

      - `AgentActor object`

        An agent acting under its own identity rather than a user's.

        - `type: optional "agent_actor"`

          default: agent_actor

        - `agent_id: string`

          The agent's ID, such as "cagt_01HX...".

      - `AdminAPIKeyActor object`

        - `type: optional "admin_api_key_actor"`

          default: admin_api_key_actor

        - `admin_api_key_id: string`

        - `ip_address: string`

        - `user_agent: string`

      - `ServiceAccountActor object`

        - `type: optional "service_account_actor"`

          default: service_account_actor

        - `ip_address: string`

        - `service_account_id: string`

        - `user_agent: string`

      - `ScimDirectorySyncActor object`

        - `type: optional "scim_directory_sync_actor"`

          default: scim_directory_sync_actor

        - `directory_id: string`

        - `workos_event_id: string`

        - `idp_connection_type: optional string or null`

      - `FederatedIdentityActor object`

        A federated external workload authenticated via a verified OIDC token.

        Carries the verified issuer, subject, and audience claims from the
        presented JWT.

        - `type: optional "federated_identity_actor"`

          default: federated_identity_actor

        - `issuer: string`

        - `subject: string`

        - `audience: optional array of string`

        - `ip_address: optional string or null`

        - `user_agent: optional string or null`

      - `FederatedActor object`

        An external identity asserted by a trusted provider — a cloud-provider
        gateway or a customer-registered federation issuer — acting without an
        Anthropic-provisioned account or service account.

        - `type: optional "federated_actor"`

          default: federated_actor

        - `provider: Aws or Azure or Gcp or Oidc`

          - `Aws object`

            Asserting party: the AWS account the organization is bound to.

            - `type: optional "aws"`

              default: aws

            - `account_id: string`

            - `signed_principal: string`

              The AWS-signed ARN of the IAM principal that requested the token.

          - `Azure object`

            Asserting party: the Azure subscription the organization is bound to.

            - `type: optional "azure"`

              default: azure

            - `subscription_id: string`

          - `Gcp object`

            Asserting party: the GCP project the organization is bound to.

            - `type: optional "gcp"`

              default: gcp

            - `project_number: string`

          - `Oidc object`

            Asserting party: a customer-registered OIDC federation issuer.

            - `type: optional "oidc"`

              default: oidc

            - `issuer: optional string or null`

              The federation issuer's URL. Null when the presented credential failed verification.

        - `ip_address: optional string or null`

        - `subject: optional string or null`

          The provider's verified identifier for the caller; its form depends on the provider.

        - `user_agent: optional string or null`

      - `AttestedDeviceActor object`

        An attested mobile device authenticated via Apple App Attest.

        - `type: optional "attested_device_actor"`

          default: attested_device_actor

        - `external_client_id: string`

        - `kid_hash: string`

        - `ip_address: optional string or null`

        - `user_agent: optional string or null`

    - `scan_project_id: string`

      Tagged ID of the scan project

    - `id: optional string`

      Unique identifier for the activity e.g. 'activity_abcd1234'

    - `access_level: optional string or null`

      Access level granted to organization members (read_only or full); only set when shared

    - `access_via: optional "member" or "organization_admin" or "organization_capability" or 3 more or null`

      How the actor was authorized to make this change: "owner" (the scan project's owner), "member" (an individually added member), "organization_share" (the project is shared with the actor's organization), "organization_admin" (an administrator of the organization's security scanning), or "organization_capability" (one of the organization's all-projects capabilities, such as "Manage all projects", which apply to every project in their workspace). Absent when no project relationship was involved (for example, an automated change); events recorded before this field was introduced omit it.

      - `"member"`

      - `"organization_admin"`

      - `"organization_capability"`

      - `"organization_share"`

      - `"owner"`

      - `"unspecified"`

    - `created_at: optional string`

      When this activity occurred.

      format: date-time

    - `organization_id: optional string or null`

      Organization ID this activity is associated with

    - `organization_uuid: optional string or null`

      Organization UUID where the activity occurred. Null when the activity is not tied to an organization (for example, login and logout events or calls to the Compliance API).

  - `ClaudeCodeSecurityScanRunUpdated object`

    A single Claude Code Security scan run was archived, unarchived, or resumed after a billing pause.

    - `type: optional "claude_code_security_scan_run_updated"`

      default: claude_code_security_scan_run_updated

    - `action: "archived" or "created" or "migrated" or 3 more`

      The state change applied to the scan run

      - `"archived"`

      - `"created"`

      - `"migrated"`

      - `"resumed"`

      - `"unarchived"`

      - `"unspecified"`

    - `actor: APIActor or UserActor or UnauthenticatedUserActor or 9 more`

      - `APIActor object`

        - `type: optional "api_actor"`

          default: api_actor

        - `api_key_id: string`

        - `ip_address: string`

        - `user_agent: string`

      - `UserActor object`

        - `type: optional "user_actor"`

          default: user_actor

        - `email_address: string`

          format: email

        - `ip_address: string`

        - `user_agent: string`

        - `user_id: string`

      - `UnauthenticatedUserActor object`

        - `type: optional "unauthenticated_user_actor"`

          default: unauthenticated_user_actor

        - `ip_address: string`

        - `user_agent: string`

        - `unauthenticated_email_address: optional string or null`

          format: email

      - `AnthropicActor object`

        - `type: optional "anthropic_actor"`

          default: anthropic_actor

        - `email_address: optional string or null`

          format: email

      - `SystemActor object`

        Automated background processing performed by Anthropic systems, acting
        without a user or customer credential.

        - `type: optional "system_actor"`

          default: system_actor

        - `service: optional string or null`

          Name of the automated process that performed the action, when known.

      - `AgentActor object`

        An agent acting under its own identity rather than a user's.

        - `type: optional "agent_actor"`

          default: agent_actor

        - `agent_id: string`

          The agent's ID, such as "cagt_01HX...".

      - `AdminAPIKeyActor object`

        - `type: optional "admin_api_key_actor"`

          default: admin_api_key_actor

        - `admin_api_key_id: string`

        - `ip_address: string`

        - `user_agent: string`

      - `ServiceAccountActor object`

        - `type: optional "service_account_actor"`

          default: service_account_actor

        - `ip_address: string`

        - `service_account_id: string`

        - `user_agent: string`

      - `ScimDirectorySyncActor object`

        - `type: optional "scim_directory_sync_actor"`

          default: scim_directory_sync_actor

        - `directory_id: string`

        - `workos_event_id: string`

        - `idp_connection_type: optional string or null`

      - `FederatedIdentityActor object`

        A federated external workload authenticated via a verified OIDC token.

        Carries the verified issuer, subject, and audience claims from the
        presented JWT.

        - `type: optional "federated_identity_actor"`

          default: federated_identity_actor

        - `issuer: string`

        - `subject: string`

        - `audience: optional array of string`

        - `ip_address: optional string or null`

        - `user_agent: optional string or null`

      - `FederatedActor object`

        An external identity asserted by a trusted provider — a cloud-provider
        gateway or a customer-registered federation issuer — acting without an
        Anthropic-provisioned account or service account.

        - `type: optional "federated_actor"`

          default: federated_actor

        - `provider: Aws or Azure or Gcp or Oidc`

          - `Aws object`

            Asserting party: the AWS account the organization is bound to.

            - `type: optional "aws"`

              default: aws

            - `account_id: string`

            - `signed_principal: string`

              The AWS-signed ARN of the IAM principal that requested the token.

          - `Azure object`

            Asserting party: the Azure subscription the organization is bound to.

            - `type: optional "azure"`

              default: azure

            - `subscription_id: string`

          - `Gcp object`

            Asserting party: the GCP project the organization is bound to.

            - `type: optional "gcp"`

              default: gcp

            - `project_number: string`

          - `Oidc object`

            Asserting party: a customer-registered OIDC federation issuer.

            - `type: optional "oidc"`

              default: oidc

            - `issuer: optional string or null`

              The federation issuer's URL. Null when the presented credential failed verification.

        - `ip_address: optional string or null`

        - `subject: optional string or null`

          The provider's verified identifier for the caller; its form depends on the provider.

        - `user_agent: optional string or null`

      - `AttestedDeviceActor object`

        An attested mobile device authenticated via Apple App Attest.

        - `type: optional "attested_device_actor"`

          default: attested_device_actor

        - `external_client_id: string`

        - `kid_hash: string`

        - `ip_address: optional string or null`

        - `user_agent: optional string or null`

    - `scan_id: string`

      Tagged ID of the scan the request named — for archive/unarchive any scan in the run, not necessarily its canonical (run_index=0) scan; for resume, the paused scan

    - `id: optional string`

      Unique identifier for the activity e.g. 'activity_abcd1234'

    - `created_at: optional string`

      When this activity occurred.

      format: date-time

    - `organization_id: optional string or null`

      Organization ID this activity is associated with

    - `organization_uuid: optional string or null`

      Organization UUID where the activity occurred. Null when the activity is not tied to an organization (for example, login and logout events or calls to the Compliance API).

  - `ClaudeCodeSecurityScanScheduleDeleted object`

    A recurring scan schedule was deleted for a Claude Code Security project.

    - `type: optional "claude_code_security_scan_schedule_deleted"`

      default: claude_code_security_scan_schedule_deleted

    - `actor: APIActor or UserActor or UnauthenticatedUserActor or 9 more`

      - `APIActor object`

        - `type: optional "api_actor"`

          default: api_actor

        - `api_key_id: string`

        - `ip_address: string`

        - `user_agent: string`

      - `UserActor object`

        - `type: optional "user_actor"`

          default: user_actor

        - `email_address: string`

          format: email

        - `ip_address: string`

        - `user_agent: string`

        - `user_id: string`

      - `UnauthenticatedUserActor object`

        - `type: optional "unauthenticated_user_actor"`

          default: unauthenticated_user_actor

        - `ip_address: string`

        - `user_agent: string`

        - `unauthenticated_email_address: optional string or null`

          format: email

      - `AnthropicActor object`

        - `type: optional "anthropic_actor"`

          default: anthropic_actor

        - `email_address: optional string or null`

          format: email

      - `SystemActor object`

        Automated background processing performed by Anthropic systems, acting
        without a user or customer credential.

        - `type: optional "system_actor"`

          default: system_actor

        - `service: optional string or null`

          Name of the automated process that performed the action, when known.

      - `AgentActor object`

        An agent acting under its own identity rather than a user's.

        - `type: optional "agent_actor"`

          default: agent_actor

        - `agent_id: string`

          The agent's ID, such as "cagt_01HX...".

      - `AdminAPIKeyActor object`

        - `type: optional "admin_api_key_actor"`

          default: admin_api_key_actor

        - `admin_api_key_id: string`

        - `ip_address: string`

        - `user_agent: string`

      - `ServiceAccountActor object`

        - `type: optional "service_account_actor"`

          default: service_account_actor

        - `ip_address: string`

        - `service_account_id: string`

        - `user_agent: string`

      - `ScimDirectorySyncActor object`

        - `type: optional "scim_directory_sync_actor"`

          default: scim_directory_sync_actor

        - `directory_id: string`

        - `workos_event_id: string`

        - `idp_connection_type: optional string or null`

      - `FederatedIdentityActor object`

        A federated external workload authenticated via a verified OIDC token.

        Carries the verified issuer, subject, and audience claims from the
        presented JWT.

        - `type: optional "federated_identity_actor"`

          default: federated_identity_actor

        - `issuer: string`

        - `subject: string`

        - `audience: optional array of string`

        - `ip_address: optional string or null`

        - `user_agent: optional string or null`

      - `FederatedActor object`

        An external identity asserted by a trusted provider — a cloud-provider
        gateway or a customer-registered federation issuer — acting without an
        Anthropic-provisioned account or service account.

        - `type: optional "federated_actor"`

          default: federated_actor

        - `provider: Aws or Azure or Gcp or Oidc`

          - `Aws object`

            Asserting party: the AWS account the organization is bound to.

            - `type: optional "aws"`

              default: aws

            - `account_id: string`

            - `signed_principal: string`

              The AWS-signed ARN of the IAM principal that requested the token.

          - `Azure object`

            Asserting party: the Azure subscription the organization is bound to.

            - `type: optional "azure"`

              default: azure

            - `subscription_id: string`

          - `Gcp object`

            Asserting party: the GCP project the organization is bound to.

            - `type: optional "gcp"`

              default: gcp

            - `project_number: string`

          - `Oidc object`

            Asserting party: a customer-registered OIDC federation issuer.

            - `type: optional "oidc"`

              default: oidc

            - `issuer: optional string or null`

              The federation issuer's URL. Null when the presented credential failed verification.

        - `ip_address: optional string or null`

        - `subject: optional string or null`

          The provider's verified identifier for the caller; its form depends on the provider.

        - `user_agent: optional string or null`

      - `AttestedDeviceActor object`

        An attested mobile device authenticated via Apple App Attest.

        - `type: optional "attested_device_actor"`

          default: attested_device_actor

        - `external_client_id: string`

        - `kid_hash: string`

        - `ip_address: optional string or null`

        - `user_agent: optional string or null`

    - `scan_project_id: string`

      Tagged ID of the scan project

    - `id: optional string`

      Unique identifier for the activity e.g. 'activity_abcd1234'

    - `created_at: optional string`

      When this activity occurred.

      format: date-time

    - `organization_id: optional string or null`

      Organization ID this activity is associated with

    - `organization_uuid: optional string or null`

      Organization UUID where the activity occurred. Null when the activity is not tied to an organization (for example, login and logout events or calls to the Compliance API).

  - `ClaudeCodeSecurityScanScheduleUpdated object`

    A recurring scan schedule was set or replaced for a Claude Code Security project.

    - `type: optional "claude_code_security_scan_schedule_updated"`

      default: claude_code_security_scan_schedule_updated

    - `actor: APIActor or UserActor or UnauthenticatedUserActor or 9 more`

      - `APIActor object`

        - `type: optional "api_actor"`

          default: api_actor

        - `api_key_id: string`

        - `ip_address: string`

        - `user_agent: string`

      - `UserActor object`

        - `type: optional "user_actor"`

          default: user_actor

        - `email_address: string`

          format: email

        - `ip_address: string`

        - `user_agent: string`

        - `user_id: string`

      - `UnauthenticatedUserActor object`

        - `type: optional "unauthenticated_user_actor"`

          default: unauthenticated_user_actor

        - `ip_address: string`

        - `user_agent: string`

        - `unauthenticated_email_address: optional string or null`

          format: email

      - `AnthropicActor object`

        - `type: optional "anthropic_actor"`

          default: anthropic_actor

        - `email_address: optional string or null`

          format: email

      - `SystemActor object`

        Automated background processing performed by Anthropic systems, acting
        without a user or customer credential.

        - `type: optional "system_actor"`

          default: system_actor

        - `service: optional string or null`

          Name of the automated process that performed the action, when known.

      - `AgentActor object`

        An agent acting under its own identity rather than a user's.

        - `type: optional "agent_actor"`

          default: agent_actor

        - `agent_id: string`

          The agent's ID, such as "cagt_01HX...".

      - `AdminAPIKeyActor object`

        - `type: optional "admin_api_key_actor"`

          default: admin_api_key_actor

        - `admin_api_key_id: string`

        - `ip_address: string`

        - `user_agent: string`

      - `ServiceAccountActor object`

        - `type: optional "service_account_actor"`

          default: service_account_actor

        - `ip_address: string`

        - `service_account_id: string`

        - `user_agent: string`

      - `ScimDirectorySyncActor object`

        - `type: optional "scim_directory_sync_actor"`

          default: scim_directory_sync_actor

        - `directory_id: string`

        - `workos_event_id: string`

        - `idp_connection_type: optional string or null`

      - `FederatedIdentityActor object`

        A federated external workload authenticated via a verified OIDC token.

        Carries the verified issuer, subject, and audience claims from the
        presented JWT.

        - `type: optional "federated_identity_actor"`

          default: federated_identity_actor

        - `issuer: string`

        - `subject: string`

        - `audience: optional array of string`

        - `ip_address: optional string or null`

        - `user_agent: optional string or null`

      - `FederatedActor object`

        An external identity asserted by a trusted provider — a cloud-provider
        gateway or a customer-registered federation issuer — acting without an
        Anthropic-provisioned account or service account.

        - `type: optional "federated_actor"`

          default: federated_actor

        - `provider: Aws or Azure or Gcp or Oidc`

          - `Aws object`

            Asserting party: the AWS account the organization is bound to.

            - `type: optional "aws"`

              default: aws

            - `account_id: string`

            - `signed_principal: string`

              The AWS-signed ARN of the IAM principal that requested the token.

          - `Azure object`

            Asserting party: the Azure subscription the organization is bound to.

            - `type: optional "azure"`

              default: azure

            - `subscription_id: string`

          - `Gcp object`

            Asserting party: the GCP project the organization is bound to.

            - `type: optional "gcp"`

              default: gcp

            - `project_number: string`

          - `Oidc object`

            Asserting party: a customer-registered OIDC federation issuer.

            - `type: optional "oidc"`

              default: oidc

            - `issuer: optional string or null`

              The federation issuer's URL. Null when the presented credential failed verification.

        - `ip_address: optional string or null`

        - `subject: optional string or null`

          The provider's verified identifier for the caller; its form depends on the provider.

        - `user_agent: optional string or null`

      - `AttestedDeviceActor object`

        An attested mobile device authenticated via Apple App Attest.

        - `type: optional "attested_device_actor"`

          default: attested_device_actor

        - `external_client_id: string`

        - `kid_hash: string`

        - `ip_address: optional string or null`

        - `user_agent: optional string or null`

    - `cadence: string`

    - `scan_project_id: string`

      Tagged ID of the scan project

    - `id: optional string`

      Unique identifier for the activity e.g. 'activity_abcd1234'

    - `created_at: optional string`

      When this activity occurred.

      format: date-time

    - `organization_id: optional string or null`

      Organization ID this activity is associated with

    - `organization_uuid: optional string or null`

      Organization UUID where the activity occurred. Null when the activity is not tied to an organization (for example, login and logout events or calls to the Compliance API).

  - `ClaudeCodeSecurityVulnerabilityDeleted object`

    A Claude Code Security vulnerability finding was permanently deleted.

    - `type: optional "claude_code_security_vulnerability_deleted"`

      default: claude_code_security_vulnerability_deleted

    - `actor: APIActor or UserActor or UnauthenticatedUserActor or 9 more`

      - `APIActor object`

        - `type: optional "api_actor"`

          default: api_actor

        - `api_key_id: string`

        - `ip_address: string`

        - `user_agent: string`

      - `UserActor object`

        - `type: optional "user_actor"`

          default: user_actor

        - `email_address: string`

          format: email

        - `ip_address: string`

        - `user_agent: string`

        - `user_id: string`

      - `UnauthenticatedUserActor object`

        - `type: optional "unauthenticated_user_actor"`

          default: unauthenticated_user_actor

        - `ip_address: string`

        - `user_agent: string`

        - `unauthenticated_email_address: optional string or null`

          format: email

      - `AnthropicActor object`

        - `type: optional "anthropic_actor"`

          default: anthropic_actor

        - `email_address: optional string or null`

          format: email

      - `SystemActor object`

        Automated background processing performed by Anthropic systems, acting
        without a user or customer credential.

        - `type: optional "system_actor"`

          default: system_actor

        - `service: optional string or null`

          Name of the automated process that performed the action, when known.

      - `AgentActor object`

        An agent acting under its own identity rather than a user's.

        - `type: optional "agent_actor"`

          default: agent_actor

        - `agent_id: string`

          The agent's ID, such as "cagt_01HX...".

      - `AdminAPIKeyActor object`

        - `type: optional "admin_api_key_actor"`

          default: admin_api_key_actor

        - `admin_api_key_id: string`

        - `ip_address: string`

        - `user_agent: string`

      - `ServiceAccountActor object`

        - `type: optional "service_account_actor"`

          default: service_account_actor

        - `ip_address: string`

        - `service_account_id: string`

        - `user_agent: string`

      - `ScimDirectorySyncActor object`

        - `type: optional "scim_directory_sync_actor"`

          default: scim_directory_sync_actor

        - `directory_id: string`

        - `workos_event_id: string`

        - `idp_connection_type: optional string or null`

      - `FederatedIdentityActor object`

        A federated external workload authenticated via a verified OIDC token.

        Carries the verified issuer, subject, and audience claims from the
        presented JWT.

        - `type: optional "federated_identity_actor"`

          default: federated_identity_actor

        - `issuer: string`

        - `subject: string`

        - `audience: optional array of string`

        - `ip_address: optional string or null`

        - `user_agent: optional string or null`

      - `FederatedActor object`

        An external identity asserted by a trusted provider — a cloud-provider
        gateway or a customer-registered federation issuer — acting without an
        Anthropic-provisioned account or service account.

        - `type: optional "federated_actor"`

          default: federated_actor

        - `provider: Aws or Azure or Gcp or Oidc`

          - `Aws object`

            Asserting party: the AWS account the organization is bound to.

            - `type: optional "aws"`

              default: aws

            - `account_id: string`

            - `signed_principal: string`

              The AWS-signed ARN of the IAM principal that requested the token.

          - `Azure object`

            Asserting party: the Azure subscription the organization is bound to.

            - `type: optional "azure"`

              default: azure

            - `subscription_id: string`

          - `Gcp object`

            Asserting party: the GCP project the organization is bound to.

            - `type: optional "gcp"`

              default: gcp

            - `project_number: string`

          - `Oidc object`

            Asserting party: a customer-registered OIDC federation issuer.

            - `type: optional "oidc"`

              default: oidc

            - `issuer: optional string or null`

              The federation issuer's URL. Null when the presented credential failed verification.

        - `ip_address: optional string or null`

        - `subject: optional string or null`

          The provider's verified identifier for the caller; its form depends on the provider.

        - `user_agent: optional string or null`

      - `AttestedDeviceActor object`

        An attested mobile device authenticated via Apple App Attest.

        - `type: optional "attested_device_actor"`

          default: attested_device_actor

        - `external_client_id: string`

        - `kid_hash: string`

        - `ip_address: optional string or null`

        - `user_agent: optional string or null`

    - `scan_id: string`

      Tagged ID of the scan the finding belonged to

    - `vulnerability_id: number`

      Numeric ID of the deleted finding, as shown in the product

    - `id: optional string`

      Unique identifier for the activity e.g. 'activity_abcd1234'

    - `created_at: optional string`

      When this activity occurred.

      format: date-time

    - `organization_id: optional string or null`

      Organization ID this activity is associated with

    - `organization_uuid: optional string or null`

      Organization UUID where the activity occurred. Null when the activity is not tied to an organization (for example, login and logout events or calls to the Compliance API).

  - `ClaudeCodeSecurityVulnerabilityFixSessionCreated object`

    A Claude Code remediation session was created for a Claude Code Security vulnerability finding.

    - `type: optional "claude_code_security_vulnerability_fix_session_created"`

      default: claude_code_security_vulnerability_fix_session_created

    - `actor: APIActor or UserActor or UnauthenticatedUserActor or 9 more`

      - `APIActor object`

        - `type: optional "api_actor"`

          default: api_actor

        - `api_key_id: string`

        - `ip_address: string`

        - `user_agent: string`

      - `UserActor object`

        - `type: optional "user_actor"`

          default: user_actor

        - `email_address: string`

          format: email

        - `ip_address: string`

        - `user_agent: string`

        - `user_id: string`

      - `UnauthenticatedUserActor object`

        - `type: optional "unauthenticated_user_actor"`

          default: unauthenticated_user_actor

        - `ip_address: string`

        - `user_agent: string`

        - `unauthenticated_email_address: optional string or null`

          format: email

      - `AnthropicActor object`

        - `type: optional "anthropic_actor"`

          default: anthropic_actor

        - `email_address: optional string or null`

          format: email

      - `SystemActor object`

        Automated background processing performed by Anthropic systems, acting
        without a user or customer credential.

        - `type: optional "system_actor"`

          default: system_actor

        - `service: optional string or null`

          Name of the automated process that performed the action, when known.

      - `AgentActor object`

        An agent acting under its own identity rather than a user's.

        - `type: optional "agent_actor"`

          default: agent_actor

        - `agent_id: string`

          The agent's ID, such as "cagt_01HX...".

      - `AdminAPIKeyActor object`

        - `type: optional "admin_api_key_actor"`

          default: admin_api_key_actor

        - `admin_api_key_id: string`

        - `ip_address: string`

        - `user_agent: string`

      - `ServiceAccountActor object`

        - `type: optional "service_account_actor"`

          default: service_account_actor

        - `ip_address: string`

        - `service_account_id: string`

        - `user_agent: string`

      - `ScimDirectorySyncActor object`

        - `type: optional "scim_directory_sync_actor"`

          default: scim_directory_sync_actor

        - `directory_id: string`

        - `workos_event_id: string`

        - `idp_connection_type: optional string or null`

      - `FederatedIdentityActor object`

        A federated external workload authenticated via a verified OIDC token.

        Carries the verified issuer, subject, and audience claims from the
        presented JWT.

        - `type: optional "federated_identity_actor"`

          default: federated_identity_actor

        - `issuer: string`

        - `subject: string`

        - `audience: optional array of string`

        - `ip_address: optional string or null`

        - `user_agent: optional string or null`

      - `FederatedActor object`

        An external identity asserted by a trusted provider — a cloud-provider
        gateway or a customer-registered federation issuer — acting without an
        Anthropic-provisioned account or service account.

        - `type: optional "federated_actor"`

          default: federated_actor

        - `provider: Aws or Azure or Gcp or Oidc`

          - `Aws object`

            Asserting party: the AWS account the organization is bound to.

            - `type: optional "aws"`

              default: aws

            - `account_id: string`

            - `signed_principal: string`

              The AWS-signed ARN of the IAM principal that requested the token.

          - `Azure object`

            Asserting party: the Azure subscription the organization is bound to.

            - `type: optional "azure"`

              default: azure

            - `subscription_id: string`

          - `Gcp object`

            Asserting party: the GCP project the organization is bound to.

            - `type: optional "gcp"`

              default: gcp

            - `project_number: string`

          - `Oidc object`

            Asserting party: a customer-registered OIDC federation issuer.

            - `type: optional "oidc"`

              default: oidc

            - `issuer: optional string or null`

              The federation issuer's URL. Null when the presented credential failed verification.

        - `ip_address: optional string or null`

        - `subject: optional string or null`

          The provider's verified identifier for the caller; its form depends on the provider.

        - `user_agent: optional string or null`

      - `AttestedDeviceActor object`

        An attested mobile device authenticated via Apple App Attest.

        - `type: optional "attested_device_actor"`

          default: attested_device_actor

        - `external_client_id: string`

        - `kid_hash: string`

        - `ip_address: optional string or null`

        - `user_agent: optional string or null`

    - `scan_id: string`

      Tagged ID of the scan the finding belongs to

    - `session_id: string`

      ID of the created remediation session

    - `id: optional string`

      Unique identifier for the activity e.g. 'activity_abcd1234'

    - `access_via: optional "member" or "organization_admin" or "organization_capability" or 3 more or null`

      How the actor was authorized to make this change: "owner" (the scan project's owner), "member" (an individually added member), "organization_share" (the project is shared with the actor's organization), "organization_admin" (an administrator of the organization's security scanning), or "organization_capability" (one of the organization's all-projects capabilities, such as "Manage all projects", which apply to every project in their workspace). Absent when no project relationship was involved; events recorded before this field was introduced omit it.

      - `"member"`

      - `"organization_admin"`

      - `"organization_capability"`

      - `"organization_share"`

      - `"owner"`

      - `"unspecified"`

    - `created_at: optional string`

      When this activity occurred.

      format: date-time

    - `finding_id: optional string or null`

      Tagged ID of the finding the session was created for, omitted from some events, such as those recorded before this field was introduced.

    - `organization_id: optional string or null`

      Organization ID this activity is associated with

    - `organization_uuid: optional string or null`

      Organization UUID where the activity occurred. Null when the activity is not tied to an organization (for example, login and logout events or calls to the Compliance API).

    - `scan_project_id: optional string or null`

      Tagged ID of the scan project the finding belongs to, omitted from some events, such as those recorded before this field was introduced.

  - `ClaudeCodeSecurityVulnerabilityUpdated object`

    A Claude Code Security vulnerability finding was dismissed, restored, marked fixed, or reopened.

    - `type: optional "claude_code_security_vulnerability_updated"`

      default: claude_code_security_vulnerability_updated

    - `action: "dismissed" or "fixed" or "restored" or 2 more`

      The state change applied to the finding

      - `"dismissed"`

      - `"fixed"`

      - `"restored"`

      - `"unfixed"`

      - `"unspecified"`

    - `actor: APIActor or UserActor or UnauthenticatedUserActor or 9 more`

      - `APIActor object`

        - `type: optional "api_actor"`

          default: api_actor

        - `api_key_id: string`

        - `ip_address: string`

        - `user_agent: string`

      - `UserActor object`

        - `type: optional "user_actor"`

          default: user_actor

        - `email_address: string`

          format: email

        - `ip_address: string`

        - `user_agent: string`

        - `user_id: string`

      - `UnauthenticatedUserActor object`

        - `type: optional "unauthenticated_user_actor"`

          default: unauthenticated_user_actor

        - `ip_address: string`

        - `user_agent: string`

        - `unauthenticated_email_address: optional string or null`

          format: email

      - `AnthropicActor object`

        - `type: optional "anthropic_actor"`

          default: anthropic_actor

        - `email_address: optional string or null`

          format: email

      - `SystemActor object`

        Automated background processing performed by Anthropic systems, acting
        without a user or customer credential.

        - `type: optional "system_actor"`

          default: system_actor

        - `service: optional string or null`

          Name of the automated process that performed the action, when known.

      - `AgentActor object`

        An agent acting under its own identity rather than a user's.

        - `type: optional "agent_actor"`

          default: agent_actor

        - `agent_id: string`

          The agent's ID, such as "cagt_01HX...".

      - `AdminAPIKeyActor object`

        - `type: optional "admin_api_key_actor"`

          default: admin_api_key_actor

        - `admin_api_key_id: string`

        - `ip_address: string`

        - `user_agent: string`

      - `ServiceAccountActor object`

        - `type: optional "service_account_actor"`

          default: service_account_actor

        - `ip_address: string`

        - `service_account_id: string`

        - `user_agent: string`

      - `ScimDirectorySyncActor object`

        - `type: optional "scim_directory_sync_actor"`

          default: scim_directory_sync_actor

        - `directory_id: string`

        - `workos_event_id: string`

        - `idp_connection_type: optional string or null`

      - `FederatedIdentityActor object`

        A federated external workload authenticated via a verified OIDC token.

        Carries the verified issuer, subject, and audience claims from the
        presented JWT.

        - `type: optional "federated_identity_actor"`

          default: federated_identity_actor

        - `issuer: string`

        - `subject: string`

        - `audience: optional array of string`

        - `ip_address: optional string or null`

        - `user_agent: optional string or null`

      - `FederatedActor object`

        An external identity asserted by a trusted provider — a cloud-provider
        gateway or a customer-registered federation issuer — acting without an
        Anthropic-provisioned account or service account.

        - `type: optional "federated_actor"`

          default: federated_actor

        - `provider: Aws or Azure or Gcp or Oidc`

          - `Aws object`

            Asserting party: the AWS account the organization is bound to.

            - `type: optional "aws"`

              default: aws

            - `account_id: string`

            - `signed_principal: string`

              The AWS-signed ARN of the IAM principal that requested the token.

          - `Azure object`

            Asserting party: the Azure subscription the organization is bound to.

            - `type: optional "azure"`

              default: azure

            - `subscription_id: string`

          - `Gcp object`

            Asserting party: the GCP project the organization is bound to.

            - `type: optional "gcp"`

              default: gcp

            - `project_number: string`

          - `Oidc object`

            Asserting party: a customer-registered OIDC federation issuer.

            - `type: optional "oidc"`

              default: oidc

            - `issuer: optional string or null`

              The federation issuer's URL. Null when the presented credential failed verification.

        - `ip_address: optional string or null`

        - `subject: optional string or null`

          The provider's verified identifier for the caller; its form depends on the provider.

        - `user_agent: optional string or null`

      - `AttestedDeviceActor object`

        An attested mobile device authenticated via Apple App Attest.

        - `type: optional "attested_device_actor"`

          default: attested_device_actor

        - `external_client_id: string`

        - `kid_hash: string`

        - `ip_address: optional string or null`

        - `user_agent: optional string or null`

    - `scan_id: string`

      Tagged ID of the scan the finding belongs to

    - `id: optional string`

      Unique identifier for the activity e.g. 'activity_abcd1234'

    - `created_at: optional string`

      When this activity occurred.

      format: date-time

    - `dismissal_reason: optional string or null`

      The categorized dismissal reason (only set when the finding was dismissed)

    - `organization_id: optional string or null`

      Organization ID this activity is associated with

    - `organization_uuid: optional string or null`

      Organization UUID where the activity occurred. Null when the activity is not tied to an organization (for example, login and logout events or calls to the Compliance API).

  - `ClaudeCodeSecurityWebhookCreated object`

    A Claude Code Security outbound webhook was created.

    - `type: optional "claude_code_security_webhook_created"`

      default: claude_code_security_webhook_created

    - `actor: APIActor or UserActor or UnauthenticatedUserActor or 9 more`

      - `APIActor object`

        - `type: optional "api_actor"`

          default: api_actor

        - `api_key_id: string`

        - `ip_address: string`

        - `user_agent: string`

      - `UserActor object`

        - `type: optional "user_actor"`

          default: user_actor

        - `email_address: string`

          format: email

        - `ip_address: string`

        - `user_agent: string`

        - `user_id: string`

      - `UnauthenticatedUserActor object`

        - `type: optional "unauthenticated_user_actor"`

          default: unauthenticated_user_actor

        - `ip_address: string`

        - `user_agent: string`

        - `unauthenticated_email_address: optional string or null`

          format: email

      - `AnthropicActor object`

        - `type: optional "anthropic_actor"`

          default: anthropic_actor

        - `email_address: optional string or null`

          format: email

      - `SystemActor object`

        Automated background processing performed by Anthropic systems, acting
        without a user or customer credential.

        - `type: optional "system_actor"`

          default: system_actor

        - `service: optional string or null`

          Name of the automated process that performed the action, when known.

      - `AgentActor object`

        An agent acting under its own identity rather than a user's.

        - `type: optional "agent_actor"`

          default: agent_actor

        - `agent_id: string`

          The agent's ID, such as "cagt_01HX...".

      - `AdminAPIKeyActor object`

        - `type: optional "admin_api_key_actor"`

          default: admin_api_key_actor

        - `admin_api_key_id: string`

        - `ip_address: string`

        - `user_agent: string`

      - `ServiceAccountActor object`

        - `type: optional "service_account_actor"`

          default: service_account_actor

        - `ip_address: string`

        - `service_account_id: string`

        - `user_agent: string`

      - `ScimDirectorySyncActor object`

        - `type: optional "scim_directory_sync_actor"`

          default: scim_directory_sync_actor

        - `directory_id: string`

        - `workos_event_id: string`

        - `idp_connection_type: optional string or null`

      - `FederatedIdentityActor object`

        A federated external workload authenticated via a verified OIDC token.

        Carries the verified issuer, subject, and audience claims from the
        presented JWT.

        - `type: optional "federated_identity_actor"`

          default: federated_identity_actor

        - `issuer: string`

        - `subject: string`

        - `audience: optional array of string`

        - `ip_address: optional string or null`

        - `user_agent: optional string or null`

      - `FederatedActor object`

        An external identity asserted by a trusted provider — a cloud-provider
        gateway or a customer-registered federation issuer — acting without an
        Anthropic-provisioned account or service account.

        - `type: optional "federated_actor"`

          default: federated_actor

        - `provider: Aws or Azure or Gcp or Oidc`

          - `Aws object`

            Asserting party: the AWS account the organization is bound to.

            - `type: optional "aws"`

              default: aws

            - `account_id: string`

            - `signed_principal: string`

              The AWS-signed ARN of the IAM principal that requested the token.

          - `Azure object`

            Asserting party: the Azure subscription the organization is bound to.

            - `type: optional "azure"`

              default: azure

            - `subscription_id: string`

          - `Gcp object`

            Asserting party: the GCP project the organization is bound to.

            - `type: optional "gcp"`

              default: gcp

            - `project_number: string`

          - `Oidc object`

            Asserting party: a customer-registered OIDC federation issuer.

            - `type: optional "oidc"`

              default: oidc

            - `issuer: optional string or null`

              The federation issuer's URL. Null when the presented credential failed verification.

        - `ip_address: optional string or null`

        - `subject: optional string or null`

          The provider's verified identifier for the caller; its form depends on the provider.

        - `user_agent: optional string or null`

      - `AttestedDeviceActor object`

        An attested mobile device authenticated via Apple App Attest.

        - `type: optional "attested_device_actor"`

          default: attested_device_actor

        - `external_client_id: string`

        - `kid_hash: string`

        - `ip_address: optional string or null`

        - `user_agent: optional string or null`

    - `url: string`

    - `webhook_id: string`

      Tagged ID of the webhook

    - `id: optional string`

      Unique identifier for the activity e.g. 'activity_abcd1234'

    - `created_at: optional string`

      When this activity occurred.

      format: date-time

    - `organization_id: optional string or null`

      Organization ID this activity is associated with

    - `organization_uuid: optional string or null`

      Organization UUID where the activity occurred. Null when the activity is not tied to an organization (for example, login and logout events or calls to the Compliance API).

    - `scan_project_id: optional string or null`

      Tagged ID of the scan project (null for organization-wide webhooks)

    - `scope: optional "all" or "organization_shared_projects" or "single_project" or "unspecified" or null`

      Which scan projects in its workspace the webhook covers: "single_project" (the one in scan_project_id, shared or private), "organization_shared_projects" (any project while it is shared with the organization), or "all" (any project, shared or private). This setting can't be changed later. Absent on records written before this field was introduced.

      - `"all"`

      - `"organization_shared_projects"`

      - `"single_project"`

      - `"unspecified"`

  - `ClaudeCodeSecurityWebhookDeleted object`

    A Claude Code Security outbound webhook was deleted.

    - `type: optional "claude_code_security_webhook_deleted"`

      default: claude_code_security_webhook_deleted

    - `actor: APIActor or UserActor or UnauthenticatedUserActor or 9 more`

      - `APIActor object`

        - `type: optional "api_actor"`

          default: api_actor

        - `api_key_id: string`

        - `ip_address: string`

        - `user_agent: string`

      - `UserActor object`

        - `type: optional "user_actor"`

          default: user_actor

        - `email_address: string`

          format: email

        - `ip_address: string`

        - `user_agent: string`

        - `user_id: string`

      - `UnauthenticatedUserActor object`

        - `type: optional "unauthenticated_user_actor"`

          default: unauthenticated_user_actor

        - `ip_address: string`

        - `user_agent: string`

        - `unauthenticated_email_address: optional string or null`

          format: email

      - `AnthropicActor object`

        - `type: optional "anthropic_actor"`

          default: anthropic_actor

        - `email_address: optional string or null`

          format: email

      - `SystemActor object`

        Automated background processing performed by Anthropic systems, acting
        without a user or customer credential.

        - `type: optional "system_actor"`

          default: system_actor

        - `service: optional string or null`

          Name of the automated process that performed the action, when known.

      - `AgentActor object`

        An agent acting under its own identity rather than a user's.

        - `type: optional "agent_actor"`

          default: agent_actor

        - `agent_id: string`

          The agent's ID, such as "cagt_01HX...".

      - `AdminAPIKeyActor object`

        - `type: optional "admin_api_key_actor"`

          default: admin_api_key_actor

        - `admin_api_key_id: string`

        - `ip_address: string`

        - `user_agent: string`

      - `ServiceAccountActor object`

        - `type: optional "service_account_actor"`

          default: service_account_actor

        - `ip_address: string`

        - `service_account_id: string`

        - `user_agent: string`

      - `ScimDirectorySyncActor object`

        - `type: optional "scim_directory_sync_actor"`

          default: scim_directory_sync_actor

        - `directory_id: string`

        - `workos_event_id: string`

        - `idp_connection_type: optional string or null`

      - `FederatedIdentityActor object`

        A federated external workload authenticated via a verified OIDC token.

        Carries the verified issuer, subject, and audience claims from the
        presented JWT.

        - `type: optional "federated_identity_actor"`

          default: federated_identity_actor

        - `issuer: string`

        - `subject: string`

        - `audience: optional array of string`

        - `ip_address: optional string or null`

        - `user_agent: optional string or null`

      - `FederatedActor object`

        An external identity asserted by a trusted provider — a cloud-provider
        gateway or a customer-registered federation issuer — acting without an
        Anthropic-provisioned account or service account.

        - `type: optional "federated_actor"`

          default: federated_actor

        - `provider: Aws or Azure or Gcp or Oidc`

          - `Aws object`

            Asserting party: the AWS account the organization is bound to.

            - `type: optional "aws"`

              default: aws

            - `account_id: string`

            - `signed_principal: string`

              The AWS-signed ARN of the IAM principal that requested the token.

          - `Azure object`

            Asserting party: the Azure subscription the organization is bound to.

            - `type: optional "azure"`

              default: azure

            - `subscription_id: string`

          - `Gcp object`

            Asserting party: the GCP project the organization is bound to.

            - `type: optional "gcp"`

              default: gcp

            - `project_number: string`

          - `Oidc object`

            Asserting party: a customer-registered OIDC federation issuer.

            - `type: optional "oidc"`

              default: oidc

            - `issuer: optional string or null`

              The federation issuer's URL. Null when the presented credential failed verification.

        - `ip_address: optional string or null`

        - `subject: optional string or null`

          The provider's verified identifier for the caller; its form depends on the provider.

        - `user_agent: optional string or null`

      - `AttestedDeviceActor object`

        An attested mobile device authenticated via Apple App Attest.

        - `type: optional "attested_device_actor"`

          default: attested_device_actor

        - `external_client_id: string`

        - `kid_hash: string`

        - `ip_address: optional string or null`

        - `user_agent: optional string or null`

    - `webhook_id: string`

      Tagged ID of the webhook

    - `id: optional string`

      Unique identifier for the activity e.g. 'activity_abcd1234'

    - `created_at: optional string`

      When this activity occurred.

      format: date-time

    - `organization_id: optional string or null`

      Organization ID this activity is associated with

    - `organization_uuid: optional string or null`

      Organization UUID where the activity occurred. Null when the activity is not tied to an organization (for example, login and logout events or calls to the Compliance API).

    - `scan_project_id: optional string or null`

      Tagged ID of the scan project (null for organization-wide webhooks)

  - `ClaudeCodeSecurityWebhookSecretUpdated object`

    The HMAC signing secret for a Claude Code Security webhook was rotated.

    - `type: optional "claude_code_security_webhook_secret_updated"`

      default: claude_code_security_webhook_secret_updated

    - `actor: APIActor or UserActor or UnauthenticatedUserActor or 9 more`

      - `APIActor object`

        - `type: optional "api_actor"`

          default: api_actor

        - `api_key_id: string`

        - `ip_address: string`

        - `user_agent: string`

      - `UserActor object`

        - `type: optional "user_actor"`

          default: user_actor

        - `email_address: string`

          format: email

        - `ip_address: string`

        - `user_agent: string`

        - `user_id: string`

      - `UnauthenticatedUserActor object`

        - `type: optional "unauthenticated_user_actor"`

          default: unauthenticated_user_actor

        - `ip_address: string`

        - `user_agent: string`

        - `unauthenticated_email_address: optional string or null`

          format: email

      - `AnthropicActor object`

        - `type: optional "anthropic_actor"`

          default: anthropic_actor

        - `email_address: optional string or null`

          format: email

      - `SystemActor object`

        Automated background processing performed by Anthropic systems, acting
        without a user or customer credential.

        - `type: optional "system_actor"`

          default: system_actor

        - `service: optional string or null`

          Name of the automated process that performed the action, when known.

      - `AgentActor object`

        An agent acting under its own identity rather than a user's.

        - `type: optional "agent_actor"`

          default: agent_actor

        - `agent_id: string`

          The agent's ID, such as "cagt_01HX...".

      - `AdminAPIKeyActor object`

        - `type: optional "admin_api_key_actor"`

          default: admin_api_key_actor

        - `admin_api_key_id: string`

        - `ip_address: string`

        - `user_agent: string`

      - `ServiceAccountActor object`

        - `type: optional "service_account_actor"`

          default: service_account_actor

        - `ip_address: string`

        - `service_account_id: string`

        - `user_agent: string`

      - `ScimDirectorySyncActor object`

        - `type: optional "scim_directory_sync_actor"`

          default: scim_directory_sync_actor

        - `directory_id: string`

        - `workos_event_id: string`

        - `idp_connection_type: optional string or null`

      - `FederatedIdentityActor object`

        A federated external workload authenticated via a verified OIDC token.

        Carries the verified issuer, subject, and audience claims from the
        presented JWT.

        - `type: optional "federated_identity_actor"`

          default: federated_identity_actor

        - `issuer: string`

        - `subject: string`

        - `audience: optional array of string`

        - `ip_address: optional string or null`

        - `user_agent: optional string or null`

      - `FederatedActor object`

        An external identity asserted by a trusted provider — a cloud-provider
        gateway or a customer-registered federation issuer — acting without an
        Anthropic-provisioned account or service account.

        - `type: optional "federated_actor"`

          default: federated_actor

        - `provider: Aws or Azure or Gcp or Oidc`

          - `Aws object`

            Asserting party: the AWS account the organization is bound to.

            - `type: optional "aws"`

              default: aws

            - `account_id: string`

            - `signed_principal: string`

              The AWS-signed ARN of the IAM principal that requested the token.

          - `Azure object`

            Asserting party: the Azure subscription the organization is bound to.

            - `type: optional "azure"`

              default: azure

            - `subscription_id: string`

          - `Gcp object`

            Asserting party: the GCP project the organization is bound to.

            - `type: optional "gcp"`

              default: gcp

            - `project_number: string`

          - `Oidc object`

            Asserting party: a customer-registered OIDC federation issuer.

            - `type: optional "oidc"`

              default: oidc

            - `issuer: optional string or null`

              The federation issuer's URL. Null when the presented credential failed verification.

        - `ip_address: optional string or null`

        - `subject: optional string or null`

          The provider's verified identifier for the caller; its form depends on the provider.

        - `user_agent: optional string or null`

      - `AttestedDeviceActor object`

        An attested mobile device authenticated via Apple App Attest.

        - `type: optional "attested_device_actor"`

          default: attested_device_actor

        - `external_client_id: string`

        - `kid_hash: string`

        - `ip_address: optional string or null`

        - `user_agent: optional string or null`

    - `webhook_id: string`

      Tagged ID of the webhook

    - `id: optional string`

      Unique identifier for the activity e.g. 'activity_abcd1234'

    - `created_at: optional string`

      When this activity occurred.

      format: date-time

    - `organization_id: optional string or null`

      Organization ID this activity is associated with

    - `organization_uuid: optional string or null`

      Organization UUID where the activity occurred. Null when the activity is not tied to an organization (for example, login and logout events or calls to the Compliance API).

    - `scan_project_id: optional string or null`

      Tagged ID of the scan project (null for organization-wide webhooks)

  - `ClaudeCodeSecurityWebhookUpdated object`

    A Claude Code Security outbound webhook was updated.

    - `type: optional "claude_code_security_webhook_updated"`

      default: claude_code_security_webhook_updated

    - `actor: APIActor or UserActor or UnauthenticatedUserActor or 9 more`

      - `APIActor object`

        - `type: optional "api_actor"`

          default: api_actor

        - `api_key_id: string`

        - `ip_address: string`

        - `user_agent: string`

      - `UserActor object`

        - `type: optional "user_actor"`

          default: user_actor

        - `email_address: string`

          format: email

        - `ip_address: string`

        - `user_agent: string`

        - `user_id: string`

      - `UnauthenticatedUserActor object`

        - `type: optional "unauthenticated_user_actor"`

          default: unauthenticated_user_actor

        - `ip_address: string`

        - `user_agent: string`

        - `unauthenticated_email_address: optional string or null`

          format: email

      - `AnthropicActor object`

        - `type: optional "anthropic_actor"`

          default: anthropic_actor

        - `email_address: optional string or null`

          format: email

      - `SystemActor object`

        Automated background processing performed by Anthropic systems, acting
        without a user or customer credential.

        - `type: optional "system_actor"`

          default: system_actor

        - `service: optional string or null`

          Name of the automated process that performed the action, when known.

      - `AgentActor object`

        An agent acting under its own identity rather than a user's.

        - `type: optional "agent_actor"`

          default: agent_actor

        - `agent_id: string`

          The agent's ID, such as "cagt_01HX...".

      - `AdminAPIKeyActor object`

        - `type: optional "admin_api_key_actor"`

          default: admin_api_key_actor

        - `admin_api_key_id: string`

        - `ip_address: string`

        - `user_agent: string`

      - `ServiceAccountActor object`

        - `type: optional "service_account_actor"`

          default: service_account_actor

        - `ip_address: string`

        - `service_account_id: string`

        - `user_agent: string`

      - `ScimDirectorySyncActor object`

        - `type: optional "scim_directory_sync_actor"`

          default: scim_directory_sync_actor

        - `directory_id: string`

        - `workos_event_id: string`

        - `idp_connection_type: optional string or null`

      - `FederatedIdentityActor object`

        A federated external workload authenticated via a verified OIDC token.

        Carries the verified issuer, subject, and audience claims from the
        presented JWT.

        - `type: optional "federated_identity_actor"`

          default: federated_identity_actor

        - `issuer: string`

        - `subject: string`

        - `audience: optional array of string`

        - `ip_address: optional string or null`

        - `user_agent: optional string or null`

      - `FederatedActor object`

        An external identity asserted by a trusted provider — a cloud-provider
        gateway or a customer-registered federation issuer — acting without an
        Anthropic-provisioned account or service account.

        - `type: optional "federated_actor"`

          default: federated_actor

        - `provider: Aws or Azure or Gcp or Oidc`

          - `Aws object`

            Asserting party: the AWS account the organization is bound to.

            - `type: optional "aws"`

              default: aws

            - `account_id: string`

            - `signed_principal: string`

              The AWS-signed ARN of the IAM principal that requested the token.

          - `Azure object`

            Asserting party: the Azure subscription the organization is bound to.

            - `type: optional "azure"`

              default: azure

            - `subscription_id: string`

          - `Gcp object`

            Asserting party: the GCP project the organization is bound to.

            - `type: optional "gcp"`

              default: gcp

            - `project_number: string`

          - `Oidc object`

            Asserting party: a customer-registered OIDC federation issuer.

            - `type: optional "oidc"`

              default: oidc

            - `issuer: optional string or null`

              The federation issuer's URL. Null when the presented credential failed verification.

        - `ip_address: optional string or null`

        - `subject: optional string or null`

          The provider's verified identifier for the caller; its form depends on the provider.

        - `user_agent: optional string or null`

      - `AttestedDeviceActor object`

        An attested mobile device authenticated via Apple App Attest.

        - `type: optional "attested_device_actor"`

          default: attested_device_actor

        - `external_client_id: string`

        - `kid_hash: string`

        - `ip_address: optional string or null`

        - `user_agent: optional string or null`

    - `webhook_id: string`

      Tagged ID of the webhook

    - `id: optional string`

      Unique identifier for the activity e.g. 'activity_abcd1234'

    - `created_at: optional string`

      When this activity occurred.

      format: date-time

    - `organization_id: optional string or null`

      Organization ID this activity is associated with

    - `organization_uuid: optional string or null`

      Organization UUID where the activity occurred. Null when the activity is not tied to an organization (for example, login and logout events or calls to the Compliance API).

    - `scan_project_id: optional string or null`

      Tagged ID of the scan project (null for organization-wide webhooks)

  - `ClaudeCodeTeamMemoryACLUpdated object`

    An RBAC group was added to or removed from the Claude Code team-memory ACL.

    - `type: optional "claude_code_team_memory_acl_updated"`

      default: claude_code_team_memory_acl_updated

    - `action: "removed" or "set" or "unspecified"`

      Whether the group was set (added/updated) or removed

      - `"removed"`

      - `"set"`

      - `"unspecified"`

    - `actor: APIActor or UserActor or UnauthenticatedUserActor or 9 more`

      - `APIActor object`

        - `type: optional "api_actor"`

          default: api_actor

        - `api_key_id: string`

        - `ip_address: string`

        - `user_agent: string`

      - `UserActor object`

        - `type: optional "user_actor"`

          default: user_actor

        - `email_address: string`

          format: email

        - `ip_address: string`

        - `user_agent: string`

        - `user_id: string`

      - `UnauthenticatedUserActor object`

        - `type: optional "unauthenticated_user_actor"`

          default: unauthenticated_user_actor

        - `ip_address: string`

        - `user_agent: string`

        - `unauthenticated_email_address: optional string or null`

          format: email

      - `AnthropicActor object`

        - `type: optional "anthropic_actor"`

          default: anthropic_actor

        - `email_address: optional string or null`

          format: email

      - `SystemActor object`

        Automated background processing performed by Anthropic systems, acting
        without a user or customer credential.

        - `type: optional "system_actor"`

          default: system_actor

        - `service: optional string or null`

          Name of the automated process that performed the action, when known.

      - `AgentActor object`

        An agent acting under its own identity rather than a user's.

        - `type: optional "agent_actor"`

          default: agent_actor

        - `agent_id: string`

          The agent's ID, such as "cagt_01HX...".

      - `AdminAPIKeyActor object`

        - `type: optional "admin_api_key_actor"`

          default: admin_api_key_actor

        - `admin_api_key_id: string`

        - `ip_address: string`

        - `user_agent: string`

      - `ServiceAccountActor object`

        - `type: optional "service_account_actor"`

          default: service_account_actor

        - `ip_address: string`

        - `service_account_id: string`

        - `user_agent: string`

      - `ScimDirectorySyncActor object`

        - `type: optional "scim_directory_sync_actor"`

          default: scim_directory_sync_actor

        - `directory_id: string`

        - `workos_event_id: string`

        - `idp_connection_type: optional string or null`

      - `FederatedIdentityActor object`

        A federated external workload authenticated via a verified OIDC token.

        Carries the verified issuer, subject, and audience claims from the
        presented JWT.

        - `type: optional "federated_identity_actor"`

          default: federated_identity_actor

        - `issuer: string`

        - `subject: string`

        - `audience: optional array of string`

        - `ip_address: optional string or null`

        - `user_agent: optional string or null`

      - `FederatedActor object`

        An external identity asserted by a trusted provider — a cloud-provider
        gateway or a customer-registered federation issuer — acting without an
        Anthropic-provisioned account or service account.

        - `type: optional "federated_actor"`

          default: federated_actor

        - `provider: Aws or Azure or Gcp or Oidc`

          - `Aws object`

            Asserting party: the AWS account the organization is bound to.

            - `type: optional "aws"`

              default: aws

            - `account_id: string`

            - `signed_principal: string`

              The AWS-signed ARN of the IAM principal that requested the token.

          - `Azure object`

            Asserting party: the Azure subscription the organization is bound to.

            - `type: optional "azure"`

              default: azure

            - `subscription_id: string`

          - `Gcp object`

            Asserting party: the GCP project the organization is bound to.

            - `type: optional "gcp"`

              default: gcp

            - `project_number: string`

          - `Oidc object`

            Asserting party: a customer-registered OIDC federation issuer.

            - `type: optional "oidc"`

              default: oidc

            - `issuer: optional string or null`

              The federation issuer's URL. Null when the presented credential failed verification.

        - `ip_address: optional string or null`

        - `subject: optional string or null`

          The provider's verified identifier for the caller; its form depends on the provider.

        - `user_agent: optional string or null`

      - `AttestedDeviceActor object`

        An attested mobile device authenticated via Apple App Attest.

        - `type: optional "attested_device_actor"`

          default: attested_device_actor

        - `external_client_id: string`

        - `kid_hash: string`

        - `ip_address: optional string or null`

        - `user_agent: optional string or null`

    - `group_id: string`

      Tagged ID of the RBAC group

    - `id: optional string`

      Unique identifier for the activity e.g. 'activity_abcd1234'

    - `access_level: optional string or null`

      Access level granted (when action=set)

    - `created_at: optional string`

      When this activity occurred.

      format: date-time

    - `organization_id: optional string or null`

      Organization ID this activity is associated with

    - `organization_uuid: optional string or null`

      Organization UUID where the activity occurred. Null when the activity is not tied to an organization (for example, login and logout events or calls to the Compliance API).

    - `previous_access_level: optional string or null`

      Access level the group had before this change; absent when the group was not previously in the access list. For removals this is the access level that was removed.

  - `ClaudeCodeTeamMemoryUpdated object`

    Claude Code team memory shared with the organization was updated.

    - `type: optional "claude_code_team_memory_updated"`

      default: claude_code_team_memory_updated

    - `actor: APIActor or UserActor or UnauthenticatedUserActor or 9 more`

      - `APIActor object`

        - `type: optional "api_actor"`

          default: api_actor

        - `api_key_id: string`

        - `ip_address: string`

        - `user_agent: string`

      - `UserActor object`

        - `type: optional "user_actor"`

          default: user_actor

        - `email_address: string`

          format: email

        - `ip_address: string`

        - `user_agent: string`

        - `user_id: string`

      - `UnauthenticatedUserActor object`

        - `type: optional "unauthenticated_user_actor"`

          default: unauthenticated_user_actor

        - `ip_address: string`

        - `user_agent: string`

        - `unauthenticated_email_address: optional string or null`

          format: email

      - `AnthropicActor object`

        - `type: optional "anthropic_actor"`

          default: anthropic_actor

        - `email_address: optional string or null`

          format: email

      - `SystemActor object`

        Automated background processing performed by Anthropic systems, acting
        without a user or customer credential.

        - `type: optional "system_actor"`

          default: system_actor

        - `service: optional string or null`

          Name of the automated process that performed the action, when known.

      - `AgentActor object`

        An agent acting under its own identity rather than a user's.

        - `type: optional "agent_actor"`

          default: agent_actor

        - `agent_id: string`

          The agent's ID, such as "cagt_01HX...".

      - `AdminAPIKeyActor object`

        - `type: optional "admin_api_key_actor"`

          default: admin_api_key_actor

        - `admin_api_key_id: string`

        - `ip_address: string`

        - `user_agent: string`

      - `ServiceAccountActor object`

        - `type: optional "service_account_actor"`

          default: service_account_actor

        - `ip_address: string`

        - `service_account_id: string`

        - `user_agent: string`

      - `ScimDirectorySyncActor object`

        - `type: optional "scim_directory_sync_actor"`

          default: scim_directory_sync_actor

        - `directory_id: string`

        - `workos_event_id: string`

        - `idp_connection_type: optional string or null`

      - `FederatedIdentityActor object`

        A federated external workload authenticated via a verified OIDC token.

        Carries the verified issuer, subject, and audience claims from the
        presented JWT.

        - `type: optional "federated_identity_actor"`

          default: federated_identity_actor

        - `issuer: string`

        - `subject: string`

        - `audience: optional array of string`

        - `ip_address: optional string or null`

        - `user_agent: optional string or null`

      - `FederatedActor object`

        An external identity asserted by a trusted provider — a cloud-provider
        gateway or a customer-registered federation issuer — acting without an
        Anthropic-provisioned account or service account.

        - `type: optional "federated_actor"`

          default: federated_actor

        - `provider: Aws or Azure or Gcp or Oidc`

          - `Aws object`

            Asserting party: the AWS account the organization is bound to.

            - `type: optional "aws"`

              default: aws

            - `account_id: string`

            - `signed_principal: string`

              The AWS-signed ARN of the IAM principal that requested the token.

          - `Azure object`

            Asserting party: the Azure subscription the organization is bound to.

            - `type: optional "azure"`

              default: azure

            - `subscription_id: string`

          - `Gcp object`

            Asserting party: the GCP project the organization is bound to.

            - `type: optional "gcp"`

              default: gcp

            - `project_number: string`

          - `Oidc object`

            Asserting party: a customer-registered OIDC federation issuer.

            - `type: optional "oidc"`

              default: oidc

            - `issuer: optional string or null`

              The federation issuer's URL. Null when the presented credential failed verification.

        - `ip_address: optional string or null`

        - `subject: optional string or null`

          The provider's verified identifier for the caller; its form depends on the provider.

        - `user_agent: optional string or null`

      - `AttestedDeviceActor object`

        An attested mobile device authenticated via Apple App Attest.

        - `type: optional "attested_device_actor"`

          default: attested_device_actor

        - `external_client_id: string`

        - `kid_hash: string`

        - `ip_address: optional string or null`

        - `user_agent: optional string or null`

    - `deleted_all: boolean`

      True when the entire team memory store for this scope was deleted in one request.

    - `id: optional string`

      Unique identifier for the activity e.g. 'activity_abcd1234'

    - `created_at: optional string`

      When this activity occurred.

      format: date-time

    - `keys_deleted: optional array of string`

      Withdrawn — never populated. See `keys_deleted_count`.

    - `keys_deleted_count: optional number or null`

      Number of team memory entries removed.

    - `keys_written: optional array of string`

      Withdrawn — never populated. See `keys_written_count`.

    - `keys_written_count: optional number or null`

      Number of team memory entries created or updated.

    - `new_checksum: optional string or null`

      Checksum of the team memory after this change.

    - `organization_id: optional string or null`

      Organization ID this activity is associated with

    - `organization_uuid: optional string or null`

      Organization UUID where the activity occurred. Null when the activity is not tied to an organization (for example, login and logout events or calls to the Compliance API).

    - `previous_checksum: optional string or null`

      Checksum of the team memory before this change; null when it did not exist.

    - `repo: optional string or null`

      Withdrawn — never populated.

    - `version: optional number or null`

      Version number of the team memory store after this change.

  - `ClaudeCodeTeamOnboardingGuideUpdated object`

    A Claude Code team onboarding guide was created, updated, or deleted.

    - `type: optional "claude_code_team_onboarding_guide_updated"`

      default: claude_code_team_onboarding_guide_updated

    - `action: "created" or "deleted" or "unspecified" or "updated"`

      The state change applied to the onboarding guide.

      - `"created"`

      - `"deleted"`

      - `"unspecified"`

      - `"updated"`

    - `actor: APIActor or UserActor or UnauthenticatedUserActor or 9 more`

      - `APIActor object`

        - `type: optional "api_actor"`

          default: api_actor

        - `api_key_id: string`

        - `ip_address: string`

        - `user_agent: string`

      - `UserActor object`

        - `type: optional "user_actor"`

          default: user_actor

        - `email_address: string`

          format: email

        - `ip_address: string`

        - `user_agent: string`

        - `user_id: string`

      - `UnauthenticatedUserActor object`

        - `type: optional "unauthenticated_user_actor"`

          default: unauthenticated_user_actor

        - `ip_address: string`

        - `user_agent: string`

        - `unauthenticated_email_address: optional string or null`

          format: email

      - `AnthropicActor object`

        - `type: optional "anthropic_actor"`

          default: anthropic_actor

        - `email_address: optional string or null`

          format: email

      - `SystemActor object`

        Automated background processing performed by Anthropic systems, acting
        without a user or customer credential.

        - `type: optional "system_actor"`

          default: system_actor

        - `service: optional string or null`

          Name of the automated process that performed the action, when known.

      - `AgentActor object`

        An agent acting under its own identity rather than a user's.

        - `type: optional "agent_actor"`

          default: agent_actor

        - `agent_id: string`

          The agent's ID, such as "cagt_01HX...".

      - `AdminAPIKeyActor object`

        - `type: optional "admin_api_key_actor"`

          default: admin_api_key_actor

        - `admin_api_key_id: string`

        - `ip_address: string`

        - `user_agent: string`

      - `ServiceAccountActor object`

        - `type: optional "service_account_actor"`

          default: service_account_actor

        - `ip_address: string`

        - `service_account_id: string`

        - `user_agent: string`

      - `ScimDirectorySyncActor object`

        - `type: optional "scim_directory_sync_actor"`

          default: scim_directory_sync_actor

        - `directory_id: string`

        - `workos_event_id: string`

        - `idp_connection_type: optional string or null`

      - `FederatedIdentityActor object`

        A federated external workload authenticated via a verified OIDC token.

        Carries the verified issuer, subject, and audience claims from the
        presented JWT.

        - `type: optional "federated_identity_actor"`

          default: federated_identity_actor

        - `issuer: string`

        - `subject: string`

        - `audience: optional array of string`

        - `ip_address: optional string or null`

        - `user_agent: optional string or null`

      - `FederatedActor object`

        An external identity asserted by a trusted provider — a cloud-provider
        gateway or a customer-registered federation issuer — acting without an
        Anthropic-provisioned account or service account.

        - `type: optional "federated_actor"`

          default: federated_actor

        - `provider: Aws or Azure or Gcp or Oidc`

          - `Aws object`

            Asserting party: the AWS account the organization is bound to.

            - `type: optional "aws"`

              default: aws

            - `account_id: string`

            - `signed_principal: string`

              The AWS-signed ARN of the IAM principal that requested the token.

          - `Azure object`

            Asserting party: the Azure subscription the organization is bound to.

            - `type: optional "azure"`

              default: azure

            - `subscription_id: string`

          - `Gcp object`

            Asserting party: the GCP project the organization is bound to.

            - `type: optional "gcp"`

              default: gcp

            - `project_number: string`

          - `Oidc object`

            Asserting party: a customer-registered OIDC federation issuer.

            - `type: optional "oidc"`

              default: oidc

            - `issuer: optional string or null`

              The federation issuer's URL. Null when the presented credential failed verification.

        - `ip_address: optional string or null`

        - `subject: optional string or null`

          The provider's verified identifier for the caller; its form depends on the provider.

        - `user_agent: optional string or null`

      - `AttestedDeviceActor object`

        An attested mobile device authenticated via Apple App Attest.

        - `type: optional "attested_device_actor"`

          default: attested_device_actor

        - `external_client_id: string`

        - `kid_hash: string`

        - `ip_address: optional string or null`

        - `user_agent: optional string or null`

    - `guide_short_code: string`

      Short code identifying the onboarding guide — the public URL handle shown in the share link.

    - `id: optional string`

      Unique identifier for the activity e.g. 'activity_abcd1234'

    - `created_at: optional string`

      When this activity occurred.

      format: date-time

    - `guide_id: optional string or null`

      Tagged ID of the onboarding guide.

    - `guide_name: optional string or null`

      Withdrawn — never populated.

    - `new_checksum: optional string or null`

      Checksum of the guide content after this change; null when the guide was deleted.

    - `organization_id: optional string or null`

      Organization ID this activity is associated with

    - `organization_uuid: optional string or null`

      Organization UUID where the activity occurred. Null when the activity is not tied to an organization (for example, login and logout events or calls to the Compliance API).

    - `previous_checksum: optional string or null`

      Checksum of the guide content before this change; null when the guide did not exist.

  - `ClaudeCodeUsageDataDeleted object`

    All of the organization's Claude Code usage data was deleted from its usage analytics.

    - `type: optional "claude_code_usage_data_deleted"`

      default: claude_code_usage_data_deleted

    - `actor: APIActor or UserActor or UnauthenticatedUserActor or 9 more`

      - `APIActor object`

        - `type: optional "api_actor"`

          default: api_actor

        - `api_key_id: string`

        - `ip_address: string`

        - `user_agent: string`

      - `UserActor object`

        - `type: optional "user_actor"`

          default: user_actor

        - `email_address: string`

          format: email

        - `ip_address: string`

        - `user_agent: string`

        - `user_id: string`

      - `UnauthenticatedUserActor object`

        - `type: optional "unauthenticated_user_actor"`

          default: unauthenticated_user_actor

        - `ip_address: string`

        - `user_agent: string`

        - `unauthenticated_email_address: optional string or null`

          format: email

      - `AnthropicActor object`

        - `type: optional "anthropic_actor"`

          default: anthropic_actor

        - `email_address: optional string or null`

          format: email

      - `SystemActor object`

        Automated background processing performed by Anthropic systems, acting
        without a user or customer credential.

        - `type: optional "system_actor"`

          default: system_actor

        - `service: optional string or null`

          Name of the automated process that performed the action, when known.

      - `AgentActor object`

        An agent acting under its own identity rather than a user's.

        - `type: optional "agent_actor"`

          default: agent_actor

        - `agent_id: string`

          The agent's ID, such as "cagt_01HX...".

      - `AdminAPIKeyActor object`

        - `type: optional "admin_api_key_actor"`

          default: admin_api_key_actor

        - `admin_api_key_id: string`

        - `ip_address: string`

        - `user_agent: string`

      - `ServiceAccountActor object`

        - `type: optional "service_account_actor"`

          default: service_account_actor

        - `ip_address: string`

        - `service_account_id: string`

        - `user_agent: string`

      - `ScimDirectorySyncActor object`

        - `type: optional "scim_directory_sync_actor"`

          default: scim_directory_sync_actor

        - `directory_id: string`

        - `workos_event_id: string`

        - `idp_connection_type: optional string or null`

      - `FederatedIdentityActor object`

        A federated external workload authenticated via a verified OIDC token.

        Carries the verified issuer, subject, and audience claims from the
        presented JWT.

        - `type: optional "federated_identity_actor"`

          default: federated_identity_actor

        - `issuer: string`

        - `subject: string`

        - `audience: optional array of string`

        - `ip_address: optional string or null`

        - `user_agent: optional string or null`

      - `FederatedActor object`

        An external identity asserted by a trusted provider — a cloud-provider
        gateway or a customer-registered federation issuer — acting without an
        Anthropic-provisioned account or service account.

        - `type: optional "federated_actor"`

          default: federated_actor

        - `provider: Aws or Azure or Gcp or Oidc`

          - `Aws object`

            Asserting party: the AWS account the organization is bound to.

            - `type: optional "aws"`

              default: aws

            - `account_id: string`

            - `signed_principal: string`

              The AWS-signed ARN of the IAM principal that requested the token.

          - `Azure object`

            Asserting party: the Azure subscription the organization is bound to.

            - `type: optional "azure"`

              default: azure

            - `subscription_id: string`

          - `Gcp object`

            Asserting party: the GCP project the organization is bound to.

            - `type: optional "gcp"`

              default: gcp

            - `project_number: string`

          - `Oidc object`

            Asserting party: a customer-registered OIDC federation issuer.

            - `type: optional "oidc"`

              default: oidc

            - `issuer: optional string or null`

              The federation issuer's URL. Null when the presented credential failed verification.

        - `ip_address: optional string or null`

        - `subject: optional string or null`

          The provider's verified identifier for the caller; its form depends on the provider.

        - `user_agent: optional string or null`

      - `AttestedDeviceActor object`

        An attested mobile device authenticated via Apple App Attest.

        - `type: optional "attested_device_actor"`

          default: attested_device_actor

        - `external_client_id: string`

        - `kid_hash: string`

        - `ip_address: optional string or null`

        - `user_agent: optional string or null`

    - `id: optional string`

      Unique identifier for the activity e.g. 'activity_abcd1234'

    - `created_at: optional string`

      When this activity occurred.

      format: date-time

    - `organization_id: optional string or null`

      Organization ID this activity is associated with

    - `organization_uuid: optional string or null`

      Organization UUID where the activity occurred. Null when the activity is not tied to an organization (for example, login and logout events or calls to the Compliance API).

  - `ClaudeCodeUserMarketplacesUpdated object`

    A user's Claude Code plugin marketplace selections were updated on Anthropic servers.

    - `type: optional "claude_code_user_marketplaces_updated"`

      default: claude_code_user_marketplaces_updated

    - `actor: APIActor or UserActor or UnauthenticatedUserActor or 9 more`

      - `APIActor object`

        - `type: optional "api_actor"`

          default: api_actor

        - `api_key_id: string`

        - `ip_address: string`

        - `user_agent: string`

      - `UserActor object`

        - `type: optional "user_actor"`

          default: user_actor

        - `email_address: string`

          format: email

        - `ip_address: string`

        - `user_agent: string`

        - `user_id: string`

      - `UnauthenticatedUserActor object`

        - `type: optional "unauthenticated_user_actor"`

          default: unauthenticated_user_actor

        - `ip_address: string`

        - `user_agent: string`

        - `unauthenticated_email_address: optional string or null`

          format: email

      - `AnthropicActor object`

        - `type: optional "anthropic_actor"`

          default: anthropic_actor

        - `email_address: optional string or null`

          format: email

      - `SystemActor object`

        Automated background processing performed by Anthropic systems, acting
        without a user or customer credential.

        - `type: optional "system_actor"`

          default: system_actor

        - `service: optional string or null`

          Name of the automated process that performed the action, when known.

      - `AgentActor object`

        An agent acting under its own identity rather than a user's.

        - `type: optional "agent_actor"`

          default: agent_actor

        - `agent_id: string`

          The agent's ID, such as "cagt_01HX...".

      - `AdminAPIKeyActor object`

        - `type: optional "admin_api_key_actor"`

          default: admin_api_key_actor

        - `admin_api_key_id: string`

        - `ip_address: string`

        - `user_agent: string`

      - `ServiceAccountActor object`

        - `type: optional "service_account_actor"`

          default: service_account_actor

        - `ip_address: string`

        - `service_account_id: string`

        - `user_agent: string`

      - `ScimDirectorySyncActor object`

        - `type: optional "scim_directory_sync_actor"`

          default: scim_directory_sync_actor

        - `directory_id: string`

        - `workos_event_id: string`

        - `idp_connection_type: optional string or null`

      - `FederatedIdentityActor object`

        A federated external workload authenticated via a verified OIDC token.

        Carries the verified issuer, subject, and audience claims from the
        presented JWT.

        - `type: optional "federated_identity_actor"`

          default: federated_identity_actor

        - `issuer: string`

        - `subject: string`

        - `audience: optional array of string`

        - `ip_address: optional string or null`

        - `user_agent: optional string or null`

      - `FederatedActor object`

        An external identity asserted by a trusted provider — a cloud-provider
        gateway or a customer-registered federation issuer — acting without an
        Anthropic-provisioned account or service account.

        - `type: optional "federated_actor"`

          default: federated_actor

        - `provider: Aws or Azure or Gcp or Oidc`

          - `Aws object`

            Asserting party: the AWS account the organization is bound to.

            - `type: optional "aws"`

              default: aws

            - `account_id: string`

            - `signed_principal: string`

              The AWS-signed ARN of the IAM principal that requested the token.

          - `Azure object`

            Asserting party: the Azure subscription the organization is bound to.

            - `type: optional "azure"`

              default: azure

            - `subscription_id: string`

          - `Gcp object`

            Asserting party: the GCP project the organization is bound to.

            - `type: optional "gcp"`

              default: gcp

            - `project_number: string`

          - `Oidc object`

            Asserting party: a customer-registered OIDC federation issuer.

            - `type: optional "oidc"`

              default: oidc

            - `issuer: optional string or null`

              The federation issuer's URL. Null when the presented credential failed verification.

        - `ip_address: optional string or null`

        - `subject: optional string or null`

          The provider's verified identifier for the caller; its form depends on the provider.

        - `user_agent: optional string or null`

      - `AttestedDeviceActor object`

        An attested mobile device authenticated via Apple App Attest.

        - `type: optional "attested_device_actor"`

          default: attested_device_actor

        - `external_client_id: string`

        - `kid_hash: string`

        - `ip_address: optional string or null`

        - `user_agent: optional string or null`

    - `deleted_all: boolean`

      True when all of the user's marketplace selections were removed in one request.

    - `id: optional string`

      Unique identifier for the activity e.g. 'activity_abcd1234'

    - `created_at: optional string`

      When this activity occurred.

      format: date-time

    - `keys_deleted: optional array of string`

      Withdrawn — never populated. See `keys_deleted_count`.

    - `keys_deleted_count: optional number or null`

      Number of marketplace selections removed.

    - `keys_written: optional array of string`

      Withdrawn — never populated. See `keys_written_count`.

    - `keys_written_count: optional number or null`

      Number of marketplace selections added or whose source changed.

    - `new_value: optional string or null`

      Withdrawn — never populated.

    - `organization_id: optional string or null`

      Organization ID this activity is associated with

    - `organization_uuid: optional string or null`

      Organization UUID where the activity occurred. Null when the activity is not tied to an organization (for example, login and logout events or calls to the Compliance API).

    - `previous_value: optional string or null`

      Withdrawn — never populated.

  - `ClaudeCodeUserMemoryUpdated object`

    A user's synced private Claude Code memory was updated or deleted on Anthropic servers.

    - `type: optional "claude_code_user_memory_updated"`

      default: claude_code_user_memory_updated

    - `actor: APIActor or UserActor or UnauthenticatedUserActor or 9 more`

      - `APIActor object`

        - `type: optional "api_actor"`

          default: api_actor

        - `api_key_id: string`

        - `ip_address: string`

        - `user_agent: string`

      - `UserActor object`

        - `type: optional "user_actor"`

          default: user_actor

        - `email_address: string`

          format: email

        - `ip_address: string`

        - `user_agent: string`

        - `user_id: string`

      - `UnauthenticatedUserActor object`

        - `type: optional "unauthenticated_user_actor"`

          default: unauthenticated_user_actor

        - `ip_address: string`

        - `user_agent: string`

        - `unauthenticated_email_address: optional string or null`

          format: email

      - `AnthropicActor object`

        - `type: optional "anthropic_actor"`

          default: anthropic_actor

        - `email_address: optional string or null`

          format: email

      - `SystemActor object`

        Automated background processing performed by Anthropic systems, acting
        without a user or customer credential.

        - `type: optional "system_actor"`

          default: system_actor

        - `service: optional string or null`

          Name of the automated process that performed the action, when known.

      - `AgentActor object`

        An agent acting under its own identity rather than a user's.

        - `type: optional "agent_actor"`

          default: agent_actor

        - `agent_id: string`

          The agent's ID, such as "cagt_01HX...".

      - `AdminAPIKeyActor object`

        - `type: optional "admin_api_key_actor"`

          default: admin_api_key_actor

        - `admin_api_key_id: string`

        - `ip_address: string`

        - `user_agent: string`

      - `ServiceAccountActor object`

        - `type: optional "service_account_actor"`

          default: service_account_actor

        - `ip_address: string`

        - `service_account_id: string`

        - `user_agent: string`

      - `ScimDirectorySyncActor object`

        - `type: optional "scim_directory_sync_actor"`

          default: scim_directory_sync_actor

        - `directory_id: string`

        - `workos_event_id: string`

        - `idp_connection_type: optional string or null`

      - `FederatedIdentityActor object`

        A federated external workload authenticated via a verified OIDC token.

        Carries the verified issuer, subject, and audience claims from the
        presented JWT.

        - `type: optional "federated_identity_actor"`

          default: federated_identity_actor

        - `issuer: string`

        - `subject: string`

        - `audience: optional array of string`

        - `ip_address: optional string or null`

        - `user_agent: optional string or null`

      - `FederatedActor object`

        An external identity asserted by a trusted provider — a cloud-provider
        gateway or a customer-registered federation issuer — acting without an
        Anthropic-provisioned account or service account.

        - `type: optional "federated_actor"`

          default: federated_actor

        - `provider: Aws or Azure or Gcp or Oidc`

          - `Aws object`

            Asserting party: the AWS account the organization is bound to.

            - `type: optional "aws"`

              default: aws

            - `account_id: string`

            - `signed_principal: string`

              The AWS-signed ARN of the IAM principal that requested the token.

          - `Azure object`

            Asserting party: the Azure subscription the organization is bound to.

            - `type: optional "azure"`

              default: azure

            - `subscription_id: string`

          - `Gcp object`

            Asserting party: the GCP project the organization is bound to.

            - `type: optional "gcp"`

              default: gcp

            - `project_number: string`

          - `Oidc object`

            Asserting party: a customer-registered OIDC federation issuer.

            - `type: optional "oidc"`

              default: oidc

            - `issuer: optional string or null`

              The federation issuer's URL. Null when the presented credential failed verification.

        - `ip_address: optional string or null`

        - `subject: optional string or null`

          The provider's verified identifier for the caller; its form depends on the provider.

        - `user_agent: optional string or null`

      - `AttestedDeviceActor object`

        An attested mobile device authenticated via Apple App Attest.

        - `type: optional "attested_device_actor"`

          default: attested_device_actor

        - `external_client_id: string`

        - `kid_hash: string`

        - `ip_address: optional string or null`

        - `user_agent: optional string or null`

    - `deleted_all: boolean`

      True when the user's entire synced memory for this scope was deleted in one request.

    - `id: optional string`

      Unique identifier for the activity e.g. 'activity_abcd1234'

    - `created_at: optional string`

      When this activity occurred.

      format: date-time

    - `keys_deleted: optional array of string`

      Withdrawn — never populated. See `keys_deleted_count`.

    - `keys_deleted_count: optional number or null`

      Number of memory file paths removed.

    - `keys_written: optional array of string`

      Withdrawn — never populated. See `keys_written_count`.

    - `keys_written_count: optional number or null`

      Number of memory file paths created or updated.

    - `new_checksum: optional string or null`

      Checksum of the user's synced memory after this change.

    - `organization_id: optional string or null`

      Organization ID this activity is associated with

    - `organization_uuid: optional string or null`

      Organization UUID where the activity occurred. Null when the activity is not tied to an organization (for example, login and logout events or calls to the Compliance API).

    - `previous_checksum: optional string or null`

      Checksum of the user's synced memory before this change; null when the store did not exist.

    - `repo: optional string or null`

      Withdrawn — never populated.

  - `ClaudeCodeUserPluginsUpdated object`

    A user's Claude Code plugin selections — which plugins are installed and enabled — were updated on Anthropic servers.

    - `type: optional "claude_code_user_plugins_updated"`

      default: claude_code_user_plugins_updated

    - `actor: APIActor or UserActor or UnauthenticatedUserActor or 9 more`

      - `APIActor object`

        - `type: optional "api_actor"`

          default: api_actor

        - `api_key_id: string`

        - `ip_address: string`

        - `user_agent: string`

      - `UserActor object`

        - `type: optional "user_actor"`

          default: user_actor

        - `email_address: string`

          format: email

        - `ip_address: string`

        - `user_agent: string`

        - `user_id: string`

      - `UnauthenticatedUserActor object`

        - `type: optional "unauthenticated_user_actor"`

          default: unauthenticated_user_actor

        - `ip_address: string`

        - `user_agent: string`

        - `unauthenticated_email_address: optional string or null`

          format: email

      - `AnthropicActor object`

        - `type: optional "anthropic_actor"`

          default: anthropic_actor

        - `email_address: optional string or null`

          format: email

      - `SystemActor object`

        Automated background processing performed by Anthropic systems, acting
        without a user or customer credential.

        - `type: optional "system_actor"`

          default: system_actor

        - `service: optional string or null`

          Name of the automated process that performed the action, when known.

      - `AgentActor object`

        An agent acting under its own identity rather than a user's.

        - `type: optional "agent_actor"`

          default: agent_actor

        - `agent_id: string`

          The agent's ID, such as "cagt_01HX...".

      - `AdminAPIKeyActor object`

        - `type: optional "admin_api_key_actor"`

          default: admin_api_key_actor

        - `admin_api_key_id: string`

        - `ip_address: string`

        - `user_agent: string`

      - `ServiceAccountActor object`

        - `type: optional "service_account_actor"`

          default: service_account_actor

        - `ip_address: string`

        - `service_account_id: string`

        - `user_agent: string`

      - `ScimDirectorySyncActor object`

        - `type: optional "scim_directory_sync_actor"`

          default: scim_directory_sync_actor

        - `directory_id: string`

        - `workos_event_id: string`

        - `idp_connection_type: optional string or null`

      - `FederatedIdentityActor object`

        A federated external workload authenticated via a verified OIDC token.

        Carries the verified issuer, subject, and audience claims from the
        presented JWT.

        - `type: optional "federated_identity_actor"`

          default: federated_identity_actor

        - `issuer: string`

        - `subject: string`

        - `audience: optional array of string`

        - `ip_address: optional string or null`

        - `user_agent: optional string or null`

      - `FederatedActor object`

        An external identity asserted by a trusted provider — a cloud-provider
        gateway or a customer-registered federation issuer — acting without an
        Anthropic-provisioned account or service account.

        - `type: optional "federated_actor"`

          default: federated_actor

        - `provider: Aws or Azure or Gcp or Oidc`

          - `Aws object`

            Asserting party: the AWS account the organization is bound to.

            - `type: optional "aws"`

              default: aws

            - `account_id: string`

            - `signed_principal: string`

              The AWS-signed ARN of the IAM principal that requested the token.

          - `Azure object`

            Asserting party: the Azure subscription the organization is bound to.

            - `type: optional "azure"`

              default: azure

            - `subscription_id: string`

          - `Gcp object`

            Asserting party: the GCP project the organization is bound to.

            - `type: optional "gcp"`

              default: gcp

            - `project_number: string`

          - `Oidc object`

            Asserting party: a customer-registered OIDC federation issuer.

            - `type: optional "oidc"`

              default: oidc

            - `issuer: optional string or null`

              The federation issuer's URL. Null when the presented credential failed verification.

        - `ip_address: optional string or null`

        - `subject: optional string or null`

          The provider's verified identifier for the caller; its form depends on the provider.

        - `user_agent: optional string or null`

      - `AttestedDeviceActor object`

        An attested mobile device authenticated via Apple App Attest.

        - `type: optional "attested_device_actor"`

          default: attested_device_actor

        - `external_client_id: string`

        - `kid_hash: string`

        - `ip_address: optional string or null`

        - `user_agent: optional string or null`

    - `deleted_all: boolean`

      True when all of the user's plugin selections were removed in one request.

    - `id: optional string`

      Unique identifier for the activity e.g. 'activity_abcd1234'

    - `created_at: optional string`

      When this activity occurred.

      format: date-time

    - `keys_deleted: optional array of string`

      Withdrawn — never populated. See `keys_deleted_count`.

    - `keys_deleted_count: optional number or null`

      Number of plugin selections removed.

    - `keys_written: optional array of string`

      Withdrawn — never populated. See `keys_written_count`.

    - `keys_written_count: optional number or null`

      Number of plugin selections added or whose enabled state changed.

    - `new_value: optional string or null`

      The targeted plugin's new enabled state, when a single plugin's state changed.

    - `organization_id: optional string or null`

      Organization ID this activity is associated with

    - `organization_uuid: optional string or null`

      Organization UUID where the activity occurred. Null when the activity is not tied to an organization (for example, login and logout events or calls to the Compliance API).

    - `previous_value: optional string or null`

      The targeted plugin's previous enabled state, when a single plugin's state changed; null when the plugin did not previously exist or multiple plugins changed.

  - `ClaudeCodeUserSettingsUpdated object`

    A user's synced Claude Code settings were updated or deleted on Anthropic servers.

    - `type: optional "claude_code_user_settings_updated"`

      default: claude_code_user_settings_updated

    - `actor: APIActor or UserActor or UnauthenticatedUserActor or 9 more`

      - `APIActor object`

        - `type: optional "api_actor"`

          default: api_actor

        - `api_key_id: string`

        - `ip_address: string`

        - `user_agent: string`

      - `UserActor object`

        - `type: optional "user_actor"`

          default: user_actor

        - `email_address: string`

          format: email

        - `ip_address: string`

        - `user_agent: string`

        - `user_id: string`

      - `UnauthenticatedUserActor object`

        - `type: optional "unauthenticated_user_actor"`

          default: unauthenticated_user_actor

        - `ip_address: string`

        - `user_agent: string`

        - `unauthenticated_email_address: optional string or null`

          format: email

      - `AnthropicActor object`

        - `type: optional "anthropic_actor"`

          default: anthropic_actor

        - `email_address: optional string or null`

          format: email

      - `SystemActor object`

        Automated background processing performed by Anthropic systems, acting
        without a user or customer credential.

        - `type: optional "system_actor"`

          default: system_actor

        - `service: optional string or null`

          Name of the automated process that performed the action, when known.

      - `AgentActor object`

        An agent acting under its own identity rather than a user's.

        - `type: optional "agent_actor"`

          default: agent_actor

        - `agent_id: string`

          The agent's ID, such as "cagt_01HX...".

      - `AdminAPIKeyActor object`

        - `type: optional "admin_api_key_actor"`

          default: admin_api_key_actor

        - `admin_api_key_id: string`

        - `ip_address: string`

        - `user_agent: string`

      - `ServiceAccountActor object`

        - `type: optional "service_account_actor"`

          default: service_account_actor

        - `ip_address: string`

        - `service_account_id: string`

        - `user_agent: string`

      - `ScimDirectorySyncActor object`

        - `type: optional "scim_directory_sync_actor"`

          default: scim_directory_sync_actor

        - `directory_id: string`

        - `workos_event_id: string`

        - `idp_connection_type: optional string or null`

      - `FederatedIdentityActor object`

        A federated external workload authenticated via a verified OIDC token.

        Carries the verified issuer, subject, and audience claims from the
        presented JWT.

        - `type: optional "federated_identity_actor"`

          default: federated_identity_actor

        - `issuer: string`

        - `subject: string`

        - `audience: optional array of string`

        - `ip_address: optional string or null`

        - `user_agent: optional string or null`

      - `FederatedActor object`

        An external identity asserted by a trusted provider — a cloud-provider
        gateway or a customer-registered federation issuer — acting without an
        Anthropic-provisioned account or service account.

        - `type: optional "federated_actor"`

          default: federated_actor

        - `provider: Aws or Azure or Gcp or Oidc`

          - `Aws object`

            Asserting party: the AWS account the organization is bound to.

            - `type: optional "aws"`

              default: aws

            - `account_id: string`

            - `signed_principal: string`

              The AWS-signed ARN of the IAM principal that requested the token.

          - `Azure object`

            Asserting party: the Azure subscription the organization is bound to.

            - `type: optional "azure"`

              default: azure

            - `subscription_id: string`

          - `Gcp object`

            Asserting party: the GCP project the organization is bound to.

            - `type: optional "gcp"`

              default: gcp

            - `project_number: string`

          - `Oidc object`

            Asserting party: a customer-registered OIDC federation issuer.

            - `type: optional "oidc"`

              default: oidc

            - `issuer: optional string or null`

              The federation issuer's URL. Null when the presented credential failed verification.

        - `ip_address: optional string or null`

        - `subject: optional string or null`

          The provider's verified identifier for the caller; its form depends on the provider.

        - `user_agent: optional string or null`

      - `AttestedDeviceActor object`

        An attested mobile device authenticated via Apple App Attest.

        - `type: optional "attested_device_actor"`

          default: attested_device_actor

        - `external_client_id: string`

        - `kid_hash: string`

        - `ip_address: optional string or null`

        - `user_agent: optional string or null`

    - `deleted_all: boolean`

      True when the user's entire synced settings store was deleted in one request.

    - `id: optional string`

      Unique identifier for the activity e.g. 'activity_abcd1234'

    - `created_at: optional string`

      When this activity occurred.

      format: date-time

    - `keys_deleted: optional array of string`

      Withdrawn — never populated. See `keys_deleted_count`.

    - `keys_deleted_count: optional number or null`

      Number of settings entries removed.

    - `keys_written: optional array of string`

      Withdrawn — never populated. See `keys_written_count`.

    - `keys_written_count: optional number or null`

      Number of settings entries created or updated.

    - `new_checksum: optional string or null`

      Checksum of the user's synced settings after this change.

    - `organization_id: optional string or null`

      Organization ID this activity is associated with

    - `organization_uuid: optional string or null`

      Organization UUID where the activity occurred. Null when the activity is not tied to an organization (for example, login and logout events or calls to the Compliance API).

    - `previous_checksum: optional string or null`

      Checksum of the user's synced settings before this change; null when the store did not exist.

  - `ClaudeDesktopDeploymentConfigurationUpdated object`

    An administrator created or replaced the organization's Claude Desktop deployment configuration, which tells members' desktop apps which inference provider to use and which desktop policies apply; the event records the resulting provider, status and version, which endpoint settings changed and the host names they pointed at before and after, which settings that run or read something on members' machines changed, and which non-URL provider / project / account / client settings changed -- not the configuration content.

    - `type: optional "claude_desktop_deployment_configuration_updated"`

      default: claude_desktop_deployment_configuration_updated

    - `actor: APIActor or UserActor or UnauthenticatedUserActor or 9 more`

      - `APIActor object`

        - `type: optional "api_actor"`

          default: api_actor

        - `api_key_id: string`

        - `ip_address: string`

        - `user_agent: string`

      - `UserActor object`

        - `type: optional "user_actor"`

          default: user_actor

        - `email_address: string`

          format: email

        - `ip_address: string`

        - `user_agent: string`

        - `user_id: string`

      - `UnauthenticatedUserActor object`

        - `type: optional "unauthenticated_user_actor"`

          default: unauthenticated_user_actor

        - `ip_address: string`

        - `user_agent: string`

        - `unauthenticated_email_address: optional string or null`

          format: email

      - `AnthropicActor object`

        - `type: optional "anthropic_actor"`

          default: anthropic_actor

        - `email_address: optional string or null`

          format: email

      - `SystemActor object`

        Automated background processing performed by Anthropic systems, acting
        without a user or customer credential.

        - `type: optional "system_actor"`

          default: system_actor

        - `service: optional string or null`

          Name of the automated process that performed the action, when known.

      - `AgentActor object`

        An agent acting under its own identity rather than a user's.

        - `type: optional "agent_actor"`

          default: agent_actor

        - `agent_id: string`

          The agent's ID, such as "cagt_01HX...".

      - `AdminAPIKeyActor object`

        - `type: optional "admin_api_key_actor"`

          default: admin_api_key_actor

        - `admin_api_key_id: string`

        - `ip_address: string`

        - `user_agent: string`

      - `ServiceAccountActor object`

        - `type: optional "service_account_actor"`

          default: service_account_actor

        - `ip_address: string`

        - `service_account_id: string`

        - `user_agent: string`

      - `ScimDirectorySyncActor object`

        - `type: optional "scim_directory_sync_actor"`

          default: scim_directory_sync_actor

        - `directory_id: string`

        - `workos_event_id: string`

        - `idp_connection_type: optional string or null`

      - `FederatedIdentityActor object`

        A federated external workload authenticated via a verified OIDC token.

        Carries the verified issuer, subject, and audience claims from the
        presented JWT.

        - `type: optional "federated_identity_actor"`

          default: federated_identity_actor

        - `issuer: string`

        - `subject: string`

        - `audience: optional array of string`

        - `ip_address: optional string or null`

        - `user_agent: optional string or null`

      - `FederatedActor object`

        An external identity asserted by a trusted provider — a cloud-provider
        gateway or a customer-registered federation issuer — acting without an
        Anthropic-provisioned account or service account.

        - `type: optional "federated_actor"`

          default: federated_actor

        - `provider: Aws or Azure or Gcp or Oidc`

          - `Aws object`

            Asserting party: the AWS account the organization is bound to.

            - `type: optional "aws"`

              default: aws

            - `account_id: string`

            - `signed_principal: string`

              The AWS-signed ARN of the IAM principal that requested the token.

          - `Azure object`

            Asserting party: the Azure subscription the organization is bound to.

            - `type: optional "azure"`

              default: azure

            - `subscription_id: string`

          - `Gcp object`

            Asserting party: the GCP project the organization is bound to.

            - `type: optional "gcp"`

              default: gcp

            - `project_number: string`

          - `Oidc object`

            Asserting party: a customer-registered OIDC federation issuer.

            - `type: optional "oidc"`

              default: oidc

            - `issuer: optional string or null`

              The federation issuer's URL. Null when the presented credential failed verification.

        - `ip_address: optional string or null`

        - `subject: optional string or null`

          The provider's verified identifier for the caller; its form depends on the provider.

        - `user_agent: optional string or null`

      - `AttestedDeviceActor object`

        An attested mobile device authenticated via Apple App Attest.

        - `type: optional "attested_device_actor"`

          default: attested_device_actor

        - `external_client_id: string`

        - `kid_hash: string`

        - `ip_address: optional string or null`

        - `user_agent: optional string or null`

    - `provider: "bedrock" or "foundry" or "gateway" or 3 more`

      The inference provider the configuration selects after the update.

      - `"bedrock"`

      - `"foundry"`

      - `"gateway"`

      - `"mantle"`

      - `"unspecified"`

      - `"vertex"`

    - `status: "active" or "disabled" or "unspecified"`

      Whether the configuration is active (delivered to members' desktop apps) or disabled after the update.

      - `"active"`

      - `"disabled"`

      - `"unspecified"`

    - `version: number`

      The configuration's version number after the update. It starts at 1 and increases by one each time the content or status changes.

    - `id: optional string`

      Unique identifier for the activity e.g. 'activity_abcd1234'

    - `created_at: optional string`

      When this activity occurred.

      format: date-time

    - `endpoint_changes: optional array of object`

      The endpoint settings -- inference endpoint, identity provider endpoints, telemetry collector, managed MCP servers, banner links (organization-wide and per group) -- whose value the update added, changed or removed, by setting path, each with the host it pointed at before and after. On the configuration's first version this lists every endpoint setting it states. Host lists that are not URLs are not endpoint entries: the workspace egress allowlist is reported under local_execution_settings_changed, extra sign-in redirect referrer hosts are not reported.

      - `host: string`

        The host the setting points at after the update, in the same form. Empty when the update removed the setting, or when its value has no recognisable host name. Equal to previous_host when another part of the URL (such as a tenant path) changed.

      - `previous_host: string`

        The host the setting pointed at before the update: a lower-case host name or IP literal, with the port when it is not 443 -- never a path or query string. Empty when the setting was not set before the update, or when its stored value has no recognisable host name.

      - `setting: string`

        The setting, by path: "inference.baseUrl", "inference.credential.ssoStartUrl", "inference.credential.oidc.issuer", ".authorizationUrl", ".tokenUrl" or ".resource", "otlp.endpoint", "banner.linkUrl", "mcp.managedServers["<server name>"].url" or "group_settings["<group id>"].banner.linkUrl" (a list element is named in brackets by its JSON-quoted name).

    - `identity_settings_changed: optional array of string`

      The settings that are not URLs but decide whose provider, project, account, tenant or client members' desktop apps use -- the provider itself ("inference.provider"), its region, the Vertex AI project, the Azure AI Foundry resource and tenant, the Bedrock sign-in account, role and region, the credential kind, the AWS region handed to a credential helper program, and the OAuth / OIDC / workforce client ids, audience and billing project; and, outside the inference settings, which preset a managed MCP server is, its search provider, tenant, client, cloud and scope ("mcp.managedServers["<server name>"].tenantId") and the claude.ai import client id ("claudeAiImport.oauthClientId") -- whose value the update added, changed or removed, given by setting path; the values themselves are never included. On the configuration's first version this lists every such setting it states.

    - `local_execution_settings_changed: optional array of string`

      The settings naming something on members' machines -- a credential helper program, a local MCP server's command, arguments or environment helper, a headers helper, a cloud SDK directory, file, CLI or named profile --, deciding what may run there without asking or where it may connect -- a managed server's tool permissions and sign-in mode, the local-server and always-allow switches, extension loading and signing, auto mode, the disabled built-in tools, the workspace egress allowlist -- or deciding which managed servers a group's members are given ("group_settings["<group id>"].mcp.managedServers", and "group_settings.entries" for the groups' priority order), whose value the update added, changed or removed, given by setting path, e.g. "inference.credential.command", "mcp.localStdioEnabled" or "mcp.managedServers["<server name>"].toolPolicy", organization-wide and per group; the values themselves are never included. On the configuration's first version this lists every such setting it states.

    - `organization_id: optional string or null`

      Organization ID this activity is associated with

    - `organization_uuid: optional string or null`

      Organization UUID where the activity occurred. Null when the activity is not tied to an organization (for example, login and logout events or calls to the Compliance API).

  - `ClaudeDirectoryCaseCreated object`

    A member of the organization opened a case in the Claude directory, such as a request for Verified status or an appeal of a directory decision.

    - `type: optional "claude_directory_case_created"`

      default: claude_directory_case_created

    - `actor: APIActor or UserActor or UnauthenticatedUserActor or 9 more`

      - `APIActor object`

        - `type: optional "api_actor"`

          default: api_actor

        - `api_key_id: string`

        - `ip_address: string`

        - `user_agent: string`

      - `UserActor object`

        - `type: optional "user_actor"`

          default: user_actor

        - `email_address: string`

          format: email

        - `ip_address: string`

        - `user_agent: string`

        - `user_id: string`

      - `UnauthenticatedUserActor object`

        - `type: optional "unauthenticated_user_actor"`

          default: unauthenticated_user_actor

        - `ip_address: string`

        - `user_agent: string`

        - `unauthenticated_email_address: optional string or null`

          format: email

      - `AnthropicActor object`

        - `type: optional "anthropic_actor"`

          default: anthropic_actor

        - `email_address: optional string or null`

          format: email

      - `SystemActor object`

        Automated background processing performed by Anthropic systems, acting
        without a user or customer credential.

        - `type: optional "system_actor"`

          default: system_actor

        - `service: optional string or null`

          Name of the automated process that performed the action, when known.

      - `AgentActor object`

        An agent acting under its own identity rather than a user's.

        - `type: optional "agent_actor"`

          default: agent_actor

        - `agent_id: string`

          The agent's ID, such as "cagt_01HX...".

      - `AdminAPIKeyActor object`

        - `type: optional "admin_api_key_actor"`

          default: admin_api_key_actor

        - `admin_api_key_id: string`

        - `ip_address: string`

        - `user_agent: string`

      - `ServiceAccountActor object`

        - `type: optional "service_account_actor"`

          default: service_account_actor

        - `ip_address: string`

        - `service_account_id: string`

        - `user_agent: string`

      - `ScimDirectorySyncActor object`

        - `type: optional "scim_directory_sync_actor"`

          default: scim_directory_sync_actor

        - `directory_id: string`

        - `workos_event_id: string`

        - `idp_connection_type: optional string or null`

      - `FederatedIdentityActor object`

        A federated external workload authenticated via a verified OIDC token.

        Carries the verified issuer, subject, and audience claims from the
        presented JWT.

        - `type: optional "federated_identity_actor"`

          default: federated_identity_actor

        - `issuer: string`

        - `subject: string`

        - `audience: optional array of string`

        - `ip_address: optional string or null`

        - `user_agent: optional string or null`

      - `FederatedActor object`

        An external identity asserted by a trusted provider — a cloud-provider
        gateway or a customer-registered federation issuer — acting without an
        Anthropic-provisioned account or service account.

        - `type: optional "federated_actor"`

          default: federated_actor

        - `provider: Aws or Azure or Gcp or Oidc`

          - `Aws object`

            Asserting party: the AWS account the organization is bound to.

            - `type: optional "aws"`

              default: aws

            - `account_id: string`

            - `signed_principal: string`

              The AWS-signed ARN of the IAM principal that requested the token.

          - `Azure object`

            Asserting party: the Azure subscription the organization is bound to.

            - `type: optional "azure"`

              default: azure

            - `subscription_id: string`

          - `Gcp object`

            Asserting party: the GCP project the organization is bound to.

            - `type: optional "gcp"`

              default: gcp

            - `project_number: string`

          - `Oidc object`

            Asserting party: a customer-registered OIDC federation issuer.

            - `type: optional "oidc"`

              default: oidc

            - `issuer: optional string or null`

              The federation issuer's URL. Null when the presented credential failed verification.

        - `ip_address: optional string or null`

        - `subject: optional string or null`

          The provider's verified identifier for the caller; its form depends on the provider.

        - `user_agent: optional string or null`

      - `AttestedDeviceActor object`

        An attested mobile device authenticated via Apple App Attest.

        - `type: optional "attested_device_actor"`

          default: attested_device_actor

        - `external_client_id: string`

        - `kid_hash: string`

        - `ip_address: optional string or null`

        - `user_agent: optional string or null`

    - `case_id: string`

      The case that was opened, e.g. "dcas_01HX...".

    - `case_type: "appeal" or "oauth_app_review" or "unspecified" or 2 more`

      What the case asks for.

      - `"appeal"`

      - `"oauth_app_review"`

      - `"unspecified"`

      - `"upload_hosts_request"`

      - `"verified_request"`

    - `id: optional string`

      Unique identifier for the activity e.g. 'activity_abcd1234'

    - `created_at: optional string`

      When this activity occurred.

      format: date-time

    - `organization_id: optional string or null`

      Organization ID this activity is associated with

    - `organization_uuid: optional string or null`

      Organization UUID where the activity occurred. Null when the activity is not tied to an organization (for example, login and logout events or calls to the Compliance API).

  - `ClaudeDirectoryCaseReplied object`

    A member of the organization replied to one of the organization's open cases in the Claude directory.

    - `type: optional "claude_directory_case_replied"`

      default: claude_directory_case_replied

    - `actor: APIActor or UserActor or UnauthenticatedUserActor or 9 more`

      - `APIActor object`

        - `type: optional "api_actor"`

          default: api_actor

        - `api_key_id: string`

        - `ip_address: string`

        - `user_agent: string`

      - `UserActor object`

        - `type: optional "user_actor"`

          default: user_actor

        - `email_address: string`

          format: email

        - `ip_address: string`

        - `user_agent: string`

        - `user_id: string`

      - `UnauthenticatedUserActor object`

        - `type: optional "unauthenticated_user_actor"`

          default: unauthenticated_user_actor

        - `ip_address: string`

        - `user_agent: string`

        - `unauthenticated_email_address: optional string or null`

          format: email

      - `AnthropicActor object`

        - `type: optional "anthropic_actor"`

          default: anthropic_actor

        - `email_address: optional string or null`

          format: email

      - `SystemActor object`

        Automated background processing performed by Anthropic systems, acting
        without a user or customer credential.

        - `type: optional "system_actor"`

          default: system_actor

        - `service: optional string or null`

          Name of the automated process that performed the action, when known.

      - `AgentActor object`

        An agent acting under its own identity rather than a user's.

        - `type: optional "agent_actor"`

          default: agent_actor

        - `agent_id: string`

          The agent's ID, such as "cagt_01HX...".

      - `AdminAPIKeyActor object`

        - `type: optional "admin_api_key_actor"`

          default: admin_api_key_actor

        - `admin_api_key_id: string`

        - `ip_address: string`

        - `user_agent: string`

      - `ServiceAccountActor object`

        - `type: optional "service_account_actor"`

          default: service_account_actor

        - `ip_address: string`

        - `service_account_id: string`

        - `user_agent: string`

      - `ScimDirectorySyncActor object`

        - `type: optional "scim_directory_sync_actor"`

          default: scim_directory_sync_actor

        - `directory_id: string`

        - `workos_event_id: string`

        - `idp_connection_type: optional string or null`

      - `FederatedIdentityActor object`

        A federated external workload authenticated via a verified OIDC token.

        Carries the verified issuer, subject, and audience claims from the
        presented JWT.

        - `type: optional "federated_identity_actor"`

          default: federated_identity_actor

        - `issuer: string`

        - `subject: string`

        - `audience: optional array of string`

        - `ip_address: optional string or null`

        - `user_agent: optional string or null`

      - `FederatedActor object`

        An external identity asserted by a trusted provider — a cloud-provider
        gateway or a customer-registered federation issuer — acting without an
        Anthropic-provisioned account or service account.

        - `type: optional "federated_actor"`

          default: federated_actor

        - `provider: Aws or Azure or Gcp or Oidc`

          - `Aws object`

            Asserting party: the AWS account the organization is bound to.

            - `type: optional "aws"`

              default: aws

            - `account_id: string`

            - `signed_principal: string`

              The AWS-signed ARN of the IAM principal that requested the token.

          - `Azure object`

            Asserting party: the Azure subscription the organization is bound to.

            - `type: optional "azure"`

              default: azure

            - `subscription_id: string`

          - `Gcp object`

            Asserting party: the GCP project the organization is bound to.

            - `type: optional "gcp"`

              default: gcp

            - `project_number: string`

          - `Oidc object`

            Asserting party: a customer-registered OIDC federation issuer.

            - `type: optional "oidc"`

              default: oidc

            - `issuer: optional string or null`

              The federation issuer's URL. Null when the presented credential failed verification.

        - `ip_address: optional string or null`

        - `subject: optional string or null`

          The provider's verified identifier for the caller; its form depends on the provider.

        - `user_agent: optional string or null`

      - `AttestedDeviceActor object`

        An attested mobile device authenticated via Apple App Attest.

        - `type: optional "attested_device_actor"`

          default: attested_device_actor

        - `external_client_id: string`

        - `kid_hash: string`

        - `ip_address: optional string or null`

        - `user_agent: optional string or null`

    - `case_id: string`

      The case that was replied to, e.g. "dcas_01HX...".

    - `case_type: "appeal" or "unspecified" or "upload_hosts_request" or "verified_request"`

      What the case asks for.

      - `"appeal"`

      - `"unspecified"`

      - `"upload_hosts_request"`

      - `"verified_request"`

    - `id: optional string`

      Unique identifier for the activity e.g. 'activity_abcd1234'

    - `created_at: optional string`

      When this activity occurred.

      format: date-time

    - `organization_id: optional string or null`

      Organization ID this activity is associated with

    - `organization_uuid: optional string or null`

      Organization UUID where the activity occurred. Null when the activity is not tied to an organization (for example, login and logout events or calls to the Compliance API).

  - `ClaudeDirectoryDomainAdded object`

    An organization added a domain name it intends to prove it controls; this is separate from the organization's email domains.

    - `type: optional "claude_directory_domain_added"`

      default: claude_directory_domain_added

    - `actor: APIActor or UserActor or UnauthenticatedUserActor or 9 more`

      - `APIActor object`

        - `type: optional "api_actor"`

          default: api_actor

        - `api_key_id: string`

        - `ip_address: string`

        - `user_agent: string`

      - `UserActor object`

        - `type: optional "user_actor"`

          default: user_actor

        - `email_address: string`

          format: email

        - `ip_address: string`

        - `user_agent: string`

        - `user_id: string`

      - `UnauthenticatedUserActor object`

        - `type: optional "unauthenticated_user_actor"`

          default: unauthenticated_user_actor

        - `ip_address: string`

        - `user_agent: string`

        - `unauthenticated_email_address: optional string or null`

          format: email

      - `AnthropicActor object`

        - `type: optional "anthropic_actor"`

          default: anthropic_actor

        - `email_address: optional string or null`

          format: email

      - `SystemActor object`

        Automated background processing performed by Anthropic systems, acting
        without a user or customer credential.

        - `type: optional "system_actor"`

          default: system_actor

        - `service: optional string or null`

          Name of the automated process that performed the action, when known.

      - `AgentActor object`

        An agent acting under its own identity rather than a user's.

        - `type: optional "agent_actor"`

          default: agent_actor

        - `agent_id: string`

          The agent's ID, such as "cagt_01HX...".

      - `AdminAPIKeyActor object`

        - `type: optional "admin_api_key_actor"`

          default: admin_api_key_actor

        - `admin_api_key_id: string`

        - `ip_address: string`

        - `user_agent: string`

      - `ServiceAccountActor object`

        - `type: optional "service_account_actor"`

          default: service_account_actor

        - `ip_address: string`

        - `service_account_id: string`

        - `user_agent: string`

      - `ScimDirectorySyncActor object`

        - `type: optional "scim_directory_sync_actor"`

          default: scim_directory_sync_actor

        - `directory_id: string`

        - `workos_event_id: string`

        - `idp_connection_type: optional string or null`

      - `FederatedIdentityActor object`

        A federated external workload authenticated via a verified OIDC token.

        Carries the verified issuer, subject, and audience claims from the
        presented JWT.

        - `type: optional "federated_identity_actor"`

          default: federated_identity_actor

        - `issuer: string`

        - `subject: string`

        - `audience: optional array of string`

        - `ip_address: optional string or null`

        - `user_agent: optional string or null`

      - `FederatedActor object`

        An external identity asserted by a trusted provider — a cloud-provider
        gateway or a customer-registered federation issuer — acting without an
        Anthropic-provisioned account or service account.

        - `type: optional "federated_actor"`

          default: federated_actor

        - `provider: Aws or Azure or Gcp or Oidc`

          - `Aws object`

            Asserting party: the AWS account the organization is bound to.

            - `type: optional "aws"`

              default: aws

            - `account_id: string`

            - `signed_principal: string`

              The AWS-signed ARN of the IAM principal that requested the token.

          - `Azure object`

            Asserting party: the Azure subscription the organization is bound to.

            - `type: optional "azure"`

              default: azure

            - `subscription_id: string`

          - `Gcp object`

            Asserting party: the GCP project the organization is bound to.

            - `type: optional "gcp"`

              default: gcp

            - `project_number: string`

          - `Oidc object`

            Asserting party: a customer-registered OIDC federation issuer.

            - `type: optional "oidc"`

              default: oidc

            - `issuer: optional string or null`

              The federation issuer's URL. Null when the presented credential failed verification.

        - `ip_address: optional string or null`

        - `subject: optional string or null`

          The provider's verified identifier for the caller; its form depends on the provider.

        - `user_agent: optional string or null`

      - `AttestedDeviceActor object`

        An attested mobile device authenticated via Apple App Attest.

        - `type: optional "attested_device_actor"`

          default: attested_device_actor

        - `external_client_id: string`

        - `kid_hash: string`

        - `ip_address: optional string or null`

        - `user_agent: optional string or null`

    - `domain: string`

      The domain name that was added, e.g. "example.com".

    - `id: optional string`

      Unique identifier for the activity e.g. 'activity_abcd1234'

    - `created_at: optional string`

      When this activity occurred.

      format: date-time

    - `organization_id: optional string or null`

      Organization ID this activity is associated with

    - `organization_uuid: optional string or null`

      Organization UUID where the activity occurred. Null when the activity is not tied to an organization (for example, login and logout events or calls to the Compliance API).

  - `ClaudeDirectoryDomainChecked object`

    A check was made of whether an organization controls a domain name it added; this is separate from the organization's email domains.

    - `type: optional "claude_directory_domain_checked"`

      default: claude_directory_domain_checked

    - `actor: APIActor or UserActor or UnauthenticatedUserActor or 9 more`

      - `APIActor object`

        - `type: optional "api_actor"`

          default: api_actor

        - `api_key_id: string`

        - `ip_address: string`

        - `user_agent: string`

      - `UserActor object`

        - `type: optional "user_actor"`

          default: user_actor

        - `email_address: string`

          format: email

        - `ip_address: string`

        - `user_agent: string`

        - `user_id: string`

      - `UnauthenticatedUserActor object`

        - `type: optional "unauthenticated_user_actor"`

          default: unauthenticated_user_actor

        - `ip_address: string`

        - `user_agent: string`

        - `unauthenticated_email_address: optional string or null`

          format: email

      - `AnthropicActor object`

        - `type: optional "anthropic_actor"`

          default: anthropic_actor

        - `email_address: optional string or null`

          format: email

      - `SystemActor object`

        Automated background processing performed by Anthropic systems, acting
        without a user or customer credential.

        - `type: optional "system_actor"`

          default: system_actor

        - `service: optional string or null`

          Name of the automated process that performed the action, when known.

      - `AgentActor object`

        An agent acting under its own identity rather than a user's.

        - `type: optional "agent_actor"`

          default: agent_actor

        - `agent_id: string`

          The agent's ID, such as "cagt_01HX...".

      - `AdminAPIKeyActor object`

        - `type: optional "admin_api_key_actor"`

          default: admin_api_key_actor

        - `admin_api_key_id: string`

        - `ip_address: string`

        - `user_agent: string`

      - `ServiceAccountActor object`

        - `type: optional "service_account_actor"`

          default: service_account_actor

        - `ip_address: string`

        - `service_account_id: string`

        - `user_agent: string`

      - `ScimDirectorySyncActor object`

        - `type: optional "scim_directory_sync_actor"`

          default: scim_directory_sync_actor

        - `directory_id: string`

        - `workos_event_id: string`

        - `idp_connection_type: optional string or null`

      - `FederatedIdentityActor object`

        A federated external workload authenticated via a verified OIDC token.

        Carries the verified issuer, subject, and audience claims from the
        presented JWT.

        - `type: optional "federated_identity_actor"`

          default: federated_identity_actor

        - `issuer: string`

        - `subject: string`

        - `audience: optional array of string`

        - `ip_address: optional string or null`

        - `user_agent: optional string or null`

      - `FederatedActor object`

        An external identity asserted by a trusted provider — a cloud-provider
        gateway or a customer-registered federation issuer — acting without an
        Anthropic-provisioned account or service account.

        - `type: optional "federated_actor"`

          default: federated_actor

        - `provider: Aws or Azure or Gcp or Oidc`

          - `Aws object`

            Asserting party: the AWS account the organization is bound to.

            - `type: optional "aws"`

              default: aws

            - `account_id: string`

            - `signed_principal: string`

              The AWS-signed ARN of the IAM principal that requested the token.

          - `Azure object`

            Asserting party: the Azure subscription the organization is bound to.

            - `type: optional "azure"`

              default: azure

            - `subscription_id: string`

          - `Gcp object`

            Asserting party: the GCP project the organization is bound to.

            - `type: optional "gcp"`

              default: gcp

            - `project_number: string`

          - `Oidc object`

            Asserting party: a customer-registered OIDC federation issuer.

            - `type: optional "oidc"`

              default: oidc

            - `issuer: optional string or null`

              The federation issuer's URL. Null when the presented credential failed verification.

        - `ip_address: optional string or null`

        - `subject: optional string or null`

          The provider's verified identifier for the caller; its form depends on the provider.

        - `user_agent: optional string or null`

      - `AttestedDeviceActor object`

        An attested mobile device authenticated via Apple App Attest.

        - `type: optional "attested_device_actor"`

          default: attested_device_actor

        - `external_client_id: string`

        - `kid_hash: string`

        - `ip_address: optional string or null`

        - `user_agent: optional string or null`

    - `domain: string`

      The domain name that was checked, e.g. "example.com".

    - `method: "dns_txt" or "unspecified"`

      How the domain name was checked. `dns_txt`: by looking for a DNS TXT record for the domain name.

      - `"dns_txt"`

      - `"unspecified"`

    - `result: "could_not_check" or "not_proven" or "proven" or "unspecified"`

      What the check found. `proven`: the DNS TXT record that proves control was found. `not_proven`: the check got a usable answer from the domain's DNS, and that record was not in it. `could_not_check`: the check got no usable answer from the domain's DNS; this says nothing about who controls the domain name.

      - `"could_not_check"`

      - `"not_proven"`

      - `"proven"`

      - `"unspecified"`

    - `id: optional string`

      Unique identifier for the activity e.g. 'activity_abcd1234'

    - `created_at: optional string`

      When this activity occurred.

      format: date-time

    - `organization_id: optional string or null`

      Organization ID this activity is associated with

    - `organization_uuid: optional string or null`

      Organization UUID where the activity occurred. Null when the activity is not tied to an organization (for example, login and logout events or calls to the Compliance API).

    - `proven_after_check: optional boolean or null`

      Whether the domain name is proven after this check. This can differ from `result`: a domain name that an earlier check proved can stay proven when this check does not find the proof.

  - `ClaudeDirectoryDomainRemoved object`

    An organization removed a domain name it had added; this is separate from the organization's email domains. Also recorded when an organization adds again a domain name that it did not prove in the time allowed: the name is removed and added anew, so a `claude_directory_domain_added` record for the same name is created just after this one.

    - `type: optional "claude_directory_domain_removed"`

      default: claude_directory_domain_removed

    - `actor: APIActor or UserActor or UnauthenticatedUserActor or 9 more`

      - `APIActor object`

        - `type: optional "api_actor"`

          default: api_actor

        - `api_key_id: string`

        - `ip_address: string`

        - `user_agent: string`

      - `UserActor object`

        - `type: optional "user_actor"`

          default: user_actor

        - `email_address: string`

          format: email

        - `ip_address: string`

        - `user_agent: string`

        - `user_id: string`

      - `UnauthenticatedUserActor object`

        - `type: optional "unauthenticated_user_actor"`

          default: unauthenticated_user_actor

        - `ip_address: string`

        - `user_agent: string`

        - `unauthenticated_email_address: optional string or null`

          format: email

      - `AnthropicActor object`

        - `type: optional "anthropic_actor"`

          default: anthropic_actor

        - `email_address: optional string or null`

          format: email

      - `SystemActor object`

        Automated background processing performed by Anthropic systems, acting
        without a user or customer credential.

        - `type: optional "system_actor"`

          default: system_actor

        - `service: optional string or null`

          Name of the automated process that performed the action, when known.

      - `AgentActor object`

        An agent acting under its own identity rather than a user's.

        - `type: optional "agent_actor"`

          default: agent_actor

        - `agent_id: string`

          The agent's ID, such as "cagt_01HX...".

      - `AdminAPIKeyActor object`

        - `type: optional "admin_api_key_actor"`

          default: admin_api_key_actor

        - `admin_api_key_id: string`

        - `ip_address: string`

        - `user_agent: string`

      - `ServiceAccountActor object`

        - `type: optional "service_account_actor"`

          default: service_account_actor

        - `ip_address: string`

        - `service_account_id: string`

        - `user_agent: string`

      - `ScimDirectorySyncActor object`

        - `type: optional "scim_directory_sync_actor"`

          default: scim_directory_sync_actor

        - `directory_id: string`

        - `workos_event_id: string`

        - `idp_connection_type: optional string or null`

      - `FederatedIdentityActor object`

        A federated external workload authenticated via a verified OIDC token.

        Carries the verified issuer, subject, and audience claims from the
        presented JWT.

        - `type: optional "federated_identity_actor"`

          default: federated_identity_actor

        - `issuer: string`

        - `subject: string`

        - `audience: optional array of string`

        - `ip_address: optional string or null`

        - `user_agent: optional string or null`

      - `FederatedActor object`

        An external identity asserted by a trusted provider — a cloud-provider
        gateway or a customer-registered federation issuer — acting without an
        Anthropic-provisioned account or service account.

        - `type: optional "federated_actor"`

          default: federated_actor

        - `provider: Aws or Azure or Gcp or Oidc`

          - `Aws object`

            Asserting party: the AWS account the organization is bound to.

            - `type: optional "aws"`

              default: aws

            - `account_id: string`

            - `signed_principal: string`

              The AWS-signed ARN of the IAM principal that requested the token.

          - `Azure object`

            Asserting party: the Azure subscription the organization is bound to.

            - `type: optional "azure"`

              default: azure

            - `subscription_id: string`

          - `Gcp object`

            Asserting party: the GCP project the organization is bound to.

            - `type: optional "gcp"`

              default: gcp

            - `project_number: string`

          - `Oidc object`

            Asserting party: a customer-registered OIDC federation issuer.

            - `type: optional "oidc"`

              default: oidc

            - `issuer: optional string or null`

              The federation issuer's URL. Null when the presented credential failed verification.

        - `ip_address: optional string or null`

        - `subject: optional string or null`

          The provider's verified identifier for the caller; its form depends on the provider.

        - `user_agent: optional string or null`

      - `AttestedDeviceActor object`

        An attested mobile device authenticated via Apple App Attest.

        - `type: optional "attested_device_actor"`

          default: attested_device_actor

        - `external_client_id: string`

        - `kid_hash: string`

        - `ip_address: optional string or null`

        - `user_agent: optional string or null`

    - `domain: string`

      The domain name that was removed, e.g. "example.com".

    - `id: optional string`

      Unique identifier for the activity e.g. 'activity_abcd1234'

    - `created_at: optional string`

      When this activity occurred.

      format: date-time

    - `organization_id: optional string or null`

      Organization ID this activity is associated with

    - `organization_uuid: optional string or null`

      Organization UUID where the activity occurred. Null when the activity is not tied to an organization (for example, login and logout events or calls to the Compliance API).

  - `ClaudeEnterpriseUpgradeCreditUpdated object`

    An organization admin cancelled, or turned back on, the monthly usage credit the organization receives for upgrading from the Team plan to the Enterprise plan, together with the recurring monthly charge that accompanies it.

    - `type: optional "claude_enterprise_upgrade_credit_updated"`

      default: claude_enterprise_upgrade_credit_updated

    - `action: "cancelled" or "resumed" or "unspecified"`

      Whether the credit was cancelled or turned back on

      - `"cancelled"`

      - `"resumed"`

      - `"unspecified"`

    - `actor: APIActor or UserActor or UnauthenticatedUserActor or 9 more`

      - `APIActor object`

        - `type: optional "api_actor"`

          default: api_actor

        - `api_key_id: string`

        - `ip_address: string`

        - `user_agent: string`

      - `UserActor object`

        - `type: optional "user_actor"`

          default: user_actor

        - `email_address: string`

          format: email

        - `ip_address: string`

        - `user_agent: string`

        - `user_id: string`

      - `UnauthenticatedUserActor object`

        - `type: optional "unauthenticated_user_actor"`

          default: unauthenticated_user_actor

        - `ip_address: string`

        - `user_agent: string`

        - `unauthenticated_email_address: optional string or null`

          format: email

      - `AnthropicActor object`

        - `type: optional "anthropic_actor"`

          default: anthropic_actor

        - `email_address: optional string or null`

          format: email

      - `SystemActor object`

        Automated background processing performed by Anthropic systems, acting
        without a user or customer credential.

        - `type: optional "system_actor"`

          default: system_actor

        - `service: optional string or null`

          Name of the automated process that performed the action, when known.

      - `AgentActor object`

        An agent acting under its own identity rather than a user's.

        - `type: optional "agent_actor"`

          default: agent_actor

        - `agent_id: string`

          The agent's ID, such as "cagt_01HX...".

      - `AdminAPIKeyActor object`

        - `type: optional "admin_api_key_actor"`

          default: admin_api_key_actor

        - `admin_api_key_id: string`

        - `ip_address: string`

        - `user_agent: string`

      - `ServiceAccountActor object`

        - `type: optional "service_account_actor"`

          default: service_account_actor

        - `ip_address: string`

        - `service_account_id: string`

        - `user_agent: string`

      - `ScimDirectorySyncActor object`

        - `type: optional "scim_directory_sync_actor"`

          default: scim_directory_sync_actor

        - `directory_id: string`

        - `workos_event_id: string`

        - `idp_connection_type: optional string or null`

      - `FederatedIdentityActor object`

        A federated external workload authenticated via a verified OIDC token.

        Carries the verified issuer, subject, and audience claims from the
        presented JWT.

        - `type: optional "federated_identity_actor"`

          default: federated_identity_actor

        - `issuer: string`

        - `subject: string`

        - `audience: optional array of string`

        - `ip_address: optional string or null`

        - `user_agent: optional string or null`

      - `FederatedActor object`

        An external identity asserted by a trusted provider — a cloud-provider
        gateway or a customer-registered federation issuer — acting without an
        Anthropic-provisioned account or service account.

        - `type: optional "federated_actor"`

          default: federated_actor

        - `provider: Aws or Azure or Gcp or Oidc`

          - `Aws object`

            Asserting party: the AWS account the organization is bound to.

            - `type: optional "aws"`

              default: aws

            - `account_id: string`

            - `signed_principal: string`

              The AWS-signed ARN of the IAM principal that requested the token.

          - `Azure object`

            Asserting party: the Azure subscription the organization is bound to.

            - `type: optional "azure"`

              default: azure

            - `subscription_id: string`

          - `Gcp object`

            Asserting party: the GCP project the organization is bound to.

            - `type: optional "gcp"`

              default: gcp

            - `project_number: string`

          - `Oidc object`

            Asserting party: a customer-registered OIDC federation issuer.

            - `type: optional "oidc"`

              default: oidc

            - `issuer: optional string or null`

              The federation issuer's URL. Null when the presented credential failed verification.

        - `ip_address: optional string or null`

        - `subject: optional string or null`

          The provider's verified identifier for the caller; its form depends on the provider.

        - `user_agent: optional string or null`

      - `AttestedDeviceActor object`

        An attested mobile device authenticated via Apple App Attest.

        - `type: optional "attested_device_actor"`

          default: attested_device_actor

        - `external_client_id: string`

        - `kid_hash: string`

        - `ip_address: optional string or null`

        - `user_agent: optional string or null`

    - `id: optional string`

      Unique identifier for the activity e.g. 'activity_abcd1234'

    - `created_at: optional string`

      When this activity occurred.

      format: date-time

    - `organization_id: optional string or null`

      Organization ID this activity is associated with

    - `organization_uuid: optional string or null`

      Organization UUID where the activity occurred. Null when the activity is not tied to an organization (for example, login and logout events or calls to the Compliance API).

  - `ClaudeFileAccessFailed object`

    A user was denied access to a file in Claude.ai.

    - `type: optional "claude_file_access_failed"`

      default: claude_file_access_failed

    - `actor: APIActor or UserActor or UnauthenticatedUserActor or 9 more`

      - `APIActor object`

        - `type: optional "api_actor"`

          default: api_actor

        - `api_key_id: string`

        - `ip_address: string`

        - `user_agent: string`

      - `UserActor object`

        - `type: optional "user_actor"`

          default: user_actor

        - `email_address: string`

          format: email

        - `ip_address: string`

        - `user_agent: string`

        - `user_id: string`

      - `UnauthenticatedUserActor object`

        - `type: optional "unauthenticated_user_actor"`

          default: unauthenticated_user_actor

        - `ip_address: string`

        - `user_agent: string`

        - `unauthenticated_email_address: optional string or null`

          format: email

      - `AnthropicActor object`

        - `type: optional "anthropic_actor"`

          default: anthropic_actor

        - `email_address: optional string or null`

          format: email

      - `SystemActor object`

        Automated background processing performed by Anthropic systems, acting
        without a user or customer credential.

        - `type: optional "system_actor"`

          default: system_actor

        - `service: optional string or null`

          Name of the automated process that performed the action, when known.

      - `AgentActor object`

        An agent acting under its own identity rather than a user's.

        - `type: optional "agent_actor"`

          default: agent_actor

        - `agent_id: string`

          The agent's ID, such as "cagt_01HX...".

      - `AdminAPIKeyActor object`

        - `type: optional "admin_api_key_actor"`

          default: admin_api_key_actor

        - `admin_api_key_id: string`

        - `ip_address: string`

        - `user_agent: string`

      - `ServiceAccountActor object`

        - `type: optional "service_account_actor"`

          default: service_account_actor

        - `ip_address: string`

        - `service_account_id: string`

        - `user_agent: string`

      - `ScimDirectorySyncActor object`

        - `type: optional "scim_directory_sync_actor"`

          default: scim_directory_sync_actor

        - `directory_id: string`

        - `workos_event_id: string`

        - `idp_connection_type: optional string or null`

      - `FederatedIdentityActor object`

        A federated external workload authenticated via a verified OIDC token.

        Carries the verified issuer, subject, and audience claims from the
        presented JWT.

        - `type: optional "federated_identity_actor"`

          default: federated_identity_actor

        - `issuer: string`

        - `subject: string`

        - `audience: optional array of string`

        - `ip_address: optional string or null`

        - `user_agent: optional string or null`

      - `FederatedActor object`

        An external identity asserted by a trusted provider — a cloud-provider
        gateway or a customer-registered federation issuer — acting without an
        Anthropic-provisioned account or service account.

        - `type: optional "federated_actor"`

          default: federated_actor

        - `provider: Aws or Azure or Gcp or Oidc`

          - `Aws object`

            Asserting party: the AWS account the organization is bound to.

            - `type: optional "aws"`

              default: aws

            - `account_id: string`

            - `signed_principal: string`

              The AWS-signed ARN of the IAM principal that requested the token.

          - `Azure object`

            Asserting party: the Azure subscription the organization is bound to.

            - `type: optional "azure"`

              default: azure

            - `subscription_id: string`

          - `Gcp object`

            Asserting party: the GCP project the organization is bound to.

            - `type: optional "gcp"`

              default: gcp

            - `project_number: string`

          - `Oidc object`

            Asserting party: a customer-registered OIDC federation issuer.

            - `type: optional "oidc"`

              default: oidc

            - `issuer: optional string or null`

              The federation issuer's URL. Null when the presented credential failed verification.

        - `ip_address: optional string or null`

        - `subject: optional string or null`

          The provider's verified identifier for the caller; its form depends on the provider.

        - `user_agent: optional string or null`

      - `AttestedDeviceActor object`

        An attested mobile device authenticated via Apple App Attest.

        - `type: optional "attested_device_actor"`

          default: attested_device_actor

        - `external_client_id: string`

        - `kid_hash: string`

        - `ip_address: optional string or null`

        - `user_agent: optional string or null`

    - `claude_file_id: string`

      The file the user was denied access to, e.g. "claude_file_01HX...".

    - `id: optional string`

      Unique identifier for the activity e.g. 'activity_abcd1234'

    - `claude_artifact_id: optional string or null`

      The artifact the file was accessed through, if any, e.g. "claude_artifact_01HX...".

    - `claude_project_id: optional string or null`

      The project the file was accessed through, if any, e.g. "claude_proj_01HX...".

    - `created_at: optional string`

      When this activity occurred.

      format: date-time

    - `organization_id: optional string or null`

      Organization ID this activity is associated with

    - `organization_uuid: optional string or null`

      Organization UUID where the activity occurred. Null when the activity is not tied to an organization (for example, login and logout events or calls to the Compliance API).

    - `filename: optional string or null`

      **Deprecated**

      Deprecated — DO NOT USE. Always empty; the file's display name is intentionally omitted.

  - `ClaudeFileExported object`

    A file was exported from Claude to an external storage destination, or a person used a Claude app to download a file from the sandbox of a chat, their own or one shared with them. Downloading several files at once is one activity. A file downloaded by its file ID is recorded as `claude_file_viewed` instead.

    - `type: optional "claude_file_exported"`

      default: claude_file_exported

    - `actor: APIActor or UserActor or UnauthenticatedUserActor or 9 more`

      - `APIActor object`

        - `type: optional "api_actor"`

          default: api_actor

        - `api_key_id: string`

        - `ip_address: string`

        - `user_agent: string`

      - `UserActor object`

        - `type: optional "user_actor"`

          default: user_actor

        - `email_address: string`

          format: email

        - `ip_address: string`

        - `user_agent: string`

        - `user_id: string`

      - `UnauthenticatedUserActor object`

        - `type: optional "unauthenticated_user_actor"`

          default: unauthenticated_user_actor

        - `ip_address: string`

        - `user_agent: string`

        - `unauthenticated_email_address: optional string or null`

          format: email

      - `AnthropicActor object`

        - `type: optional "anthropic_actor"`

          default: anthropic_actor

        - `email_address: optional string or null`

          format: email

      - `SystemActor object`

        Automated background processing performed by Anthropic systems, acting
        without a user or customer credential.

        - `type: optional "system_actor"`

          default: system_actor

        - `service: optional string or null`

          Name of the automated process that performed the action, when known.

      - `AgentActor object`

        An agent acting under its own identity rather than a user's.

        - `type: optional "agent_actor"`

          default: agent_actor

        - `agent_id: string`

          The agent's ID, such as "cagt_01HX...".

      - `AdminAPIKeyActor object`

        - `type: optional "admin_api_key_actor"`

          default: admin_api_key_actor

        - `admin_api_key_id: string`

        - `ip_address: string`

        - `user_agent: string`

      - `ServiceAccountActor object`

        - `type: optional "service_account_actor"`

          default: service_account_actor

        - `ip_address: string`

        - `service_account_id: string`

        - `user_agent: string`

      - `ScimDirectorySyncActor object`

        - `type: optional "scim_directory_sync_actor"`

          default: scim_directory_sync_actor

        - `directory_id: string`

        - `workos_event_id: string`

        - `idp_connection_type: optional string or null`

      - `FederatedIdentityActor object`

        A federated external workload authenticated via a verified OIDC token.

        Carries the verified issuer, subject, and audience claims from the
        presented JWT.

        - `type: optional "federated_identity_actor"`

          default: federated_identity_actor

        - `issuer: string`

        - `subject: string`

        - `audience: optional array of string`

        - `ip_address: optional string or null`

        - `user_agent: optional string or null`

      - `FederatedActor object`

        An external identity asserted by a trusted provider — a cloud-provider
        gateway or a customer-registered federation issuer — acting without an
        Anthropic-provisioned account or service account.

        - `type: optional "federated_actor"`

          default: federated_actor

        - `provider: Aws or Azure or Gcp or Oidc`

          - `Aws object`

            Asserting party: the AWS account the organization is bound to.

            - `type: optional "aws"`

              default: aws

            - `account_id: string`

            - `signed_principal: string`

              The AWS-signed ARN of the IAM principal that requested the token.

          - `Azure object`

            Asserting party: the Azure subscription the organization is bound to.

            - `type: optional "azure"`

              default: azure

            - `subscription_id: string`

          - `Gcp object`

            Asserting party: the GCP project the organization is bound to.

            - `type: optional "gcp"`

              default: gcp

            - `project_number: string`

          - `Oidc object`

            Asserting party: a customer-registered OIDC federation issuer.

            - `type: optional "oidc"`

              default: oidc

            - `issuer: optional string or null`

              The federation issuer's URL. Null when the presented credential failed verification.

        - `ip_address: optional string or null`

        - `subject: optional string or null`

          The provider's verified identifier for the caller; its form depends on the provider.

        - `user_agent: optional string or null`

      - `AttestedDeviceActor object`

        An attested mobile device authenticated via Apple App Attest.

        - `type: optional "attested_device_actor"`

          default: attested_device_actor

        - `external_client_id: string`

        - `kid_hash: string`

        - `ip_address: optional string or null`

        - `user_agent: optional string or null`

    - `export_destination: "connector" or "device" or "google_drive" or "unspecified"`

      The destination the file was exported to.

      - `"connector"`

      - `"device"`

      - `"google_drive"`

      - `"unspecified"`

    - `id: optional string`

      Unique identifier for the activity e.g. 'activity_abcd1234'

    - `claude_chat_id: optional string or null`

      The chat conversation the file was exported from, if the export originated in a chat, e.g. "claude_chat_01HX...".

    - `claude_file_id: optional string or null`

      The exported file, e.g. "claude_file_01HX...", if the file has a stored file record; files that exist only inside a session have no file ID.

    - `created_at: optional string`

      When this activity occurred.

      format: date-time

    - `destination_confirmed: optional boolean or null`

      Whether the destination confirmed that it received the whole file. False means the destination did not confirm receipt of the whole file; some or all of it was sent, and the destination may have kept it. Set when export_destination is connector.

    - `destination_origin: optional string or null`

      Scheme, host and port of the storage the file was sent to, e.g. "https://upload.example.com"; the path and query are never included. If the host could contain a key or token, it is replaced by the connector's listed upload host that it matched, e.g. "*.example.com", or by "credential-redacted.invalid" when that listed host could contain one too; the scheme and port are kept. Set when export_destination is connector, unless the organization has a customer-managed key.

    - `file_sha256: optional string or null`

      SHA-256 digest (lowercase hex) of the exported file's bytes, so an auditor can match the event to a copy of the file; the file itself is never recorded. Set when export_destination is connector, unless the organization has a customer-managed key.

    - `mcp_server_id: optional string or null`

      Tagged ID of the connector (MCP server) the file was sent to, e.g. "mcpsrv_01Ab...". Set when export_destination is connector.

    - `organization_id: optional string or null`

      Organization ID this activity is associated with

    - `organization_uuid: optional string or null`

      Organization UUID where the activity occurred. Null when the activity is not tied to an organization (for example, login and logout events or calls to the Compliance API).

    - `size_bytes: optional number or null`

      Size of the exported file in bytes. Set when export_destination is connector.

    - `filename: string`

      **Deprecated**

      No longer populated. Where `claude_file_id` is present, resolve the name via the Compliance API files endpoint; sandbox and desktop exports carry no file id.

  - `ClaudeFileImported object`

    Claude downloaded a file, or part of one, from a connector.

    - `type: optional "claude_file_imported"`

      default: claude_file_imported

    - `actor: APIActor or UserActor or UnauthenticatedUserActor or 9 more`

      - `APIActor object`

        - `type: optional "api_actor"`

          default: api_actor

        - `api_key_id: string`

        - `ip_address: string`

        - `user_agent: string`

      - `UserActor object`

        - `type: optional "user_actor"`

          default: user_actor

        - `email_address: string`

          format: email

        - `ip_address: string`

        - `user_agent: string`

        - `user_id: string`

      - `UnauthenticatedUserActor object`

        - `type: optional "unauthenticated_user_actor"`

          default: unauthenticated_user_actor

        - `ip_address: string`

        - `user_agent: string`

        - `unauthenticated_email_address: optional string or null`

          format: email

      - `AnthropicActor object`

        - `type: optional "anthropic_actor"`

          default: anthropic_actor

        - `email_address: optional string or null`

          format: email

      - `SystemActor object`

        Automated background processing performed by Anthropic systems, acting
        without a user or customer credential.

        - `type: optional "system_actor"`

          default: system_actor

        - `service: optional string or null`

          Name of the automated process that performed the action, when known.

      - `AgentActor object`

        An agent acting under its own identity rather than a user's.

        - `type: optional "agent_actor"`

          default: agent_actor

        - `agent_id: string`

          The agent's ID, such as "cagt_01HX...".

      - `AdminAPIKeyActor object`

        - `type: optional "admin_api_key_actor"`

          default: admin_api_key_actor

        - `admin_api_key_id: string`

        - `ip_address: string`

        - `user_agent: string`

      - `ServiceAccountActor object`

        - `type: optional "service_account_actor"`

          default: service_account_actor

        - `ip_address: string`

        - `service_account_id: string`

        - `user_agent: string`

      - `ScimDirectorySyncActor object`

        - `type: optional "scim_directory_sync_actor"`

          default: scim_directory_sync_actor

        - `directory_id: string`

        - `workos_event_id: string`

        - `idp_connection_type: optional string or null`

      - `FederatedIdentityActor object`

        A federated external workload authenticated via a verified OIDC token.

        Carries the verified issuer, subject, and audience claims from the
        presented JWT.

        - `type: optional "federated_identity_actor"`

          default: federated_identity_actor

        - `issuer: string`

        - `subject: string`

        - `audience: optional array of string`

        - `ip_address: optional string or null`

        - `user_agent: optional string or null`

      - `FederatedActor object`

        An external identity asserted by a trusted provider — a cloud-provider
        gateway or a customer-registered federation issuer — acting without an
        Anthropic-provisioned account or service account.

        - `type: optional "federated_actor"`

          default: federated_actor

        - `provider: Aws or Azure or Gcp or Oidc`

          - `Aws object`

            Asserting party: the AWS account the organization is bound to.

            - `type: optional "aws"`

              default: aws

            - `account_id: string`

            - `signed_principal: string`

              The AWS-signed ARN of the IAM principal that requested the token.

          - `Azure object`

            Asserting party: the Azure subscription the organization is bound to.

            - `type: optional "azure"`

              default: azure

            - `subscription_id: string`

          - `Gcp object`

            Asserting party: the GCP project the organization is bound to.

            - `type: optional "gcp"`

              default: gcp

            - `project_number: string`

          - `Oidc object`

            Asserting party: a customer-registered OIDC federation issuer.

            - `type: optional "oidc"`

              default: oidc

            - `issuer: optional string or null`

              The federation issuer's URL. Null when the presented credential failed verification.

        - `ip_address: optional string or null`

        - `subject: optional string or null`

          The provider's verified identifier for the caller; its form depends on the provider.

        - `user_agent: optional string or null`

      - `AttestedDeviceActor object`

        An attested mobile device authenticated via Apple App Attest.

        - `type: optional "attested_device_actor"`

          default: attested_device_actor

        - `external_client_id: string`

        - `kid_hash: string`

        - `ip_address: optional string or null`

        - `user_agent: optional string or null`

    - `mcp_server_id: string`

      ID of the connector (MCP server) that the file came from, e.g. "mcpsrv_01Ab...".

    - `size_bytes: number`

      Size of the whole file in bytes.

    - `id: optional string`

      Unique identifier for the activity e.g. 'activity_abcd1234'

    - `claude_chat_id: optional string or null`

      ID of the chat that the file was downloaded for, e.g. "claude_chat_01HX...". Null if it wasn't downloaded for a chat, or if the chat is incognito or couldn't be confirmed.

    - `created_at: optional string`

      When this activity occurred.

      format: date-time

    - `file_sha256: optional string or null`

      SHA-256 digest of the file's contents, in lowercase hex. Null if the file was downloaded in parts, if the download didn't finish, or if the organization has a customer-managed key.

    - `organization_id: optional string or null`

      Organization ID this activity is associated with

    - `organization_uuid: optional string or null`

      Organization UUID where the activity occurred. Null when the activity is not tied to an organization (for example, login and logout events or calls to the Compliance API).

    - `source_origin: optional string or null`

      Scheme, host and port that the file came from, e.g. "https://files.example.com", without the path and query. A host that could contain a key or token appears as its match in the connector's host list, e.g. "*.example.com", or as "credential-redacted.invalid". Null if the organization has a customer-managed key.

  - `ClaudeFileTextExtracted object`

    Text was extracted from a file that a user added, and the file had a Microsoft Purview sensitivity label.

    - `type: optional "claude_file_text_extracted"`

      default: claude_file_text_extracted

    - `actor: APIActor or UserActor or UnauthenticatedUserActor or 9 more`

      - `APIActor object`

        - `type: optional "api_actor"`

          default: api_actor

        - `api_key_id: string`

        - `ip_address: string`

        - `user_agent: string`

      - `UserActor object`

        - `type: optional "user_actor"`

          default: user_actor

        - `email_address: string`

          format: email

        - `ip_address: string`

        - `user_agent: string`

        - `user_id: string`

      - `UnauthenticatedUserActor object`

        - `type: optional "unauthenticated_user_actor"`

          default: unauthenticated_user_actor

        - `ip_address: string`

        - `user_agent: string`

        - `unauthenticated_email_address: optional string or null`

          format: email

      - `AnthropicActor object`

        - `type: optional "anthropic_actor"`

          default: anthropic_actor

        - `email_address: optional string or null`

          format: email

      - `SystemActor object`

        Automated background processing performed by Anthropic systems, acting
        without a user or customer credential.

        - `type: optional "system_actor"`

          default: system_actor

        - `service: optional string or null`

          Name of the automated process that performed the action, when known.

      - `AgentActor object`

        An agent acting under its own identity rather than a user's.

        - `type: optional "agent_actor"`

          default: agent_actor

        - `agent_id: string`

          The agent's ID, such as "cagt_01HX...".

      - `AdminAPIKeyActor object`

        - `type: optional "admin_api_key_actor"`

          default: admin_api_key_actor

        - `admin_api_key_id: string`

        - `ip_address: string`

        - `user_agent: string`

      - `ServiceAccountActor object`

        - `type: optional "service_account_actor"`

          default: service_account_actor

        - `ip_address: string`

        - `service_account_id: string`

        - `user_agent: string`

      - `ScimDirectorySyncActor object`

        - `type: optional "scim_directory_sync_actor"`

          default: scim_directory_sync_actor

        - `directory_id: string`

        - `workos_event_id: string`

        - `idp_connection_type: optional string or null`

      - `FederatedIdentityActor object`

        A federated external workload authenticated via a verified OIDC token.

        Carries the verified issuer, subject, and audience claims from the
        presented JWT.

        - `type: optional "federated_identity_actor"`

          default: federated_identity_actor

        - `issuer: string`

        - `subject: string`

        - `audience: optional array of string`

        - `ip_address: optional string or null`

        - `user_agent: optional string or null`

      - `FederatedActor object`

        An external identity asserted by a trusted provider — a cloud-provider
        gateway or a customer-registered federation issuer — acting without an
        Anthropic-provisioned account or service account.

        - `type: optional "federated_actor"`

          default: federated_actor

        - `provider: Aws or Azure or Gcp or Oidc`

          - `Aws object`

            Asserting party: the AWS account the organization is bound to.

            - `type: optional "aws"`

              default: aws

            - `account_id: string`

            - `signed_principal: string`

              The AWS-signed ARN of the IAM principal that requested the token.

          - `Azure object`

            Asserting party: the Azure subscription the organization is bound to.

            - `type: optional "azure"`

              default: azure

            - `subscription_id: string`

          - `Gcp object`

            Asserting party: the GCP project the organization is bound to.

            - `type: optional "gcp"`

              default: gcp

            - `project_number: string`

          - `Oidc object`

            Asserting party: a customer-registered OIDC federation issuer.

            - `type: optional "oidc"`

              default: oidc

            - `issuer: optional string or null`

              The federation issuer's URL. Null when the presented credential failed verification.

        - `ip_address: optional string or null`

        - `subject: optional string or null`

          The provider's verified identifier for the caller; its form depends on the provider.

        - `user_agent: optional string or null`

      - `AttestedDeviceActor object`

        An attested mobile device authenticated via Apple App Attest.

        - `type: optional "attested_device_actor"`

          default: attested_device_actor

        - `external_client_id: string`

        - `kid_hash: string`

        - `ip_address: optional string or null`

        - `user_agent: optional string or null`

    - `purview_sensitivity_labels: Found or NotApplicable or Unreadable or NotChecked`

      The Microsoft Purview sensitivity labels that the file had when its text was extracted. The original file is not kept, so the record names no file. No record does not mean no label, as the labels of some files are not read. A file that is also uploaded has a separate upload record. The values come from unsigned text inside the file, so they are a signal to alert on and not proof of how the file is classified.

      - `Found object`

        The file's labels were read. If `labels` is empty, every place where a file of this type can store a label was read, and the file has no label other than ones marked disabled or removed.

        - `type: optional "found"`

          default: found

        - `labels: optional array of object`

          The labels that the file applies, in no particular order: at most 16, and no two with the same `label_id` and `entra_tenant_id`. If there is at least one, others may exist, because part of the file could not be read, the file names more than 16, or an ID in it is not a GUID.

          - `label_id: string`

            ID of the label in Microsoft Purview, a lowercase GUID.

          - `entra_tenant_id: optional string or null`

            Directory (tenant) ID of the Microsoft Entra tenant that the label belongs to, a lowercase GUID. Null or absent when the file does not name exactly one tenant for the label, or names something that is not a GUID.

          - `has_protection: optional boolean or null`

            Whether the file says that the label encrypts it. Null or absent when the file does not say.

          - `label_name: optional string or null`

            The name that the file gives the label, at most 256 characters. Returned only in file metadata and on the files of chat messages, not in the Activity Feed. It can differ from the label's display name in Microsoft Purview, so use `label_id` to look that up. Null or absent when no name was recorded, for example because the file stores no usable name or was uploaded before Anthropic began recording names.

          - `set_at: optional string or null`

            When the file says the label was applied, in UTC and whole seconds. Null or absent when it gives no time that can be read.

            format: date-time

      - `NotApplicable object`

        Labels are not read from files of this type, whether or not such a file could hold one.

        - `type: optional "not_applicable"`

          default: not_applicable

      - `Unreadable object`

        No label could be read because of the file itself, for example because it is damaged or in an older Office format such as .doc.

        - `type: optional "unreadable"`

          default: unreadable

      - `NotChecked object`

        The read was not made or not completed for a reason that has nothing to do with the file's content, such as a timeout.

        - `type: optional "not_checked"`

          default: not_checked

    - `id: optional string`

      Unique identifier for the activity e.g. 'activity_abcd1234'

    - `created_at: optional string`

      When this activity occurred.

      format: date-time

    - `organization_id: optional string or null`

      Organization ID this activity is associated with

    - `organization_uuid: optional string or null`

      Organization UUID where the activity occurred. Null when the activity is not tied to an organization (for example, login and logout events or calls to the Compliance API).

  - `ClaudeFileViewed object`

    A user viewed a file in Claude.ai.

    - `type: optional "claude_file_viewed"`

      default: claude_file_viewed

    - `actor: APIActor or UserActor or UnauthenticatedUserActor or 9 more`

      - `APIActor object`

        - `type: optional "api_actor"`

          default: api_actor

        - `api_key_id: string`

        - `ip_address: string`

        - `user_agent: string`

      - `UserActor object`

        - `type: optional "user_actor"`

          default: user_actor

        - `email_address: string`

          format: email

        - `ip_address: string`

        - `user_agent: string`

        - `user_id: string`

      - `UnauthenticatedUserActor object`

        - `type: optional "unauthenticated_user_actor"`

          default: unauthenticated_user_actor

        - `ip_address: string`

        - `user_agent: string`

        - `unauthenticated_email_address: optional string or null`

          format: email

      - `AnthropicActor object`

        - `type: optional "anthropic_actor"`

          default: anthropic_actor

        - `email_address: optional string or null`

          format: email

      - `SystemActor object`

        Automated background processing performed by Anthropic systems, acting
        without a user or customer credential.

        - `type: optional "system_actor"`

          default: system_actor

        - `service: optional string or null`

          Name of the automated process that performed the action, when known.

      - `AgentActor object`

        An agent acting under its own identity rather than a user's.

        - `type: optional "agent_actor"`

          default: agent_actor

        - `agent_id: string`

          The agent's ID, such as "cagt_01HX...".

      - `AdminAPIKeyActor object`

        - `type: optional "admin_api_key_actor"`

          default: admin_api_key_actor

        - `admin_api_key_id: string`

        - `ip_address: string`

        - `user_agent: string`

      - `ServiceAccountActor object`

        - `type: optional "service_account_actor"`

          default: service_account_actor

        - `ip_address: string`

        - `service_account_id: string`

        - `user_agent: string`

      - `ScimDirectorySyncActor object`

        - `type: optional "scim_directory_sync_actor"`

          default: scim_directory_sync_actor

        - `directory_id: string`

        - `workos_event_id: string`

        - `idp_connection_type: optional string or null`

      - `FederatedIdentityActor object`

        A federated external workload authenticated via a verified OIDC token.

        Carries the verified issuer, subject, and audience claims from the
        presented JWT.

        - `type: optional "federated_identity_actor"`

          default: federated_identity_actor

        - `issuer: string`

        - `subject: string`

        - `audience: optional array of string`

        - `ip_address: optional string or null`

        - `user_agent: optional string or null`

      - `FederatedActor object`

        An external identity asserted by a trusted provider — a cloud-provider
        gateway or a customer-registered federation issuer — acting without an
        Anthropic-provisioned account or service account.

        - `type: optional "federated_actor"`

          default: federated_actor

        - `provider: Aws or Azure or Gcp or Oidc`

          - `Aws object`

            Asserting party: the AWS account the organization is bound to.

            - `type: optional "aws"`

              default: aws

            - `account_id: string`

            - `signed_principal: string`

              The AWS-signed ARN of the IAM principal that requested the token.

          - `Azure object`

            Asserting party: the Azure subscription the organization is bound to.

            - `type: optional "azure"`

              default: azure

            - `subscription_id: string`

          - `Gcp object`

            Asserting party: the GCP project the organization is bound to.

            - `type: optional "gcp"`

              default: gcp

            - `project_number: string`

          - `Oidc object`

            Asserting party: a customer-registered OIDC federation issuer.

            - `type: optional "oidc"`

              default: oidc

            - `issuer: optional string or null`

              The federation issuer's URL. Null when the presented credential failed verification.

        - `ip_address: optional string or null`

        - `subject: optional string or null`

          The provider's verified identifier for the caller; its form depends on the provider.

        - `user_agent: optional string or null`

      - `AttestedDeviceActor object`

        An attested mobile device authenticated via Apple App Attest.

        - `type: optional "attested_device_actor"`

          default: attested_device_actor

        - `external_client_id: string`

        - `kid_hash: string`

        - `ip_address: optional string or null`

        - `user_agent: optional string or null`

    - `claude_file_id: string`

      The file that was viewed, e.g. "claude_file_01HX...".

    - `id: optional string`

      Unique identifier for the activity e.g. 'activity_abcd1234'

    - `claude_artifact_id: optional string or null`

      The artifact the file was accessed through, if any, e.g. "claude_artifact_01HX...".

    - `claude_project_id: optional string or null`

      The project the file was accessed through, if any, e.g. "claude_proj_01HX...".

    - `created_at: optional string`

      When this activity occurred.

      format: date-time

    - `organization_id: optional string or null`

      Organization ID this activity is associated with

    - `organization_uuid: optional string or null`

      Organization UUID where the activity occurred. Null when the activity is not tied to an organization (for example, login and logout events or calls to the Compliance API).

    - `filename: optional string or null`

      **Deprecated**

      Deprecated — DO NOT USE. Always empty; the file's display name is intentionally omitted.

  - `ClaudeInsightsAttributionSettingUpdated object`

    An organization admin set the organization's setting that allows Smart Reports to be opened in the rendering that attributes findings to individual, identified members (off: no member can open that rendering). Every write is recorded, so the two values are equal when the setting was written with the value it already had.

    - `type: optional "claude_insights_attribution_setting_updated"`

      default: claude_insights_attribution_setting_updated

    - `actor: APIActor or UserActor or UnauthenticatedUserActor or 9 more`

      - `APIActor object`

        - `type: optional "api_actor"`

          default: api_actor

        - `api_key_id: string`

        - `ip_address: string`

        - `user_agent: string`

      - `UserActor object`

        - `type: optional "user_actor"`

          default: user_actor

        - `email_address: string`

          format: email

        - `ip_address: string`

        - `user_agent: string`

        - `user_id: string`

      - `UnauthenticatedUserActor object`

        - `type: optional "unauthenticated_user_actor"`

          default: unauthenticated_user_actor

        - `ip_address: string`

        - `user_agent: string`

        - `unauthenticated_email_address: optional string or null`

          format: email

      - `AnthropicActor object`

        - `type: optional "anthropic_actor"`

          default: anthropic_actor

        - `email_address: optional string or null`

          format: email

      - `SystemActor object`

        Automated background processing performed by Anthropic systems, acting
        without a user or customer credential.

        - `type: optional "system_actor"`

          default: system_actor

        - `service: optional string or null`

          Name of the automated process that performed the action, when known.

      - `AgentActor object`

        An agent acting under its own identity rather than a user's.

        - `type: optional "agent_actor"`

          default: agent_actor

        - `agent_id: string`

          The agent's ID, such as "cagt_01HX...".

      - `AdminAPIKeyActor object`

        - `type: optional "admin_api_key_actor"`

          default: admin_api_key_actor

        - `admin_api_key_id: string`

        - `ip_address: string`

        - `user_agent: string`

      - `ServiceAccountActor object`

        - `type: optional "service_account_actor"`

          default: service_account_actor

        - `ip_address: string`

        - `service_account_id: string`

        - `user_agent: string`

      - `ScimDirectorySyncActor object`

        - `type: optional "scim_directory_sync_actor"`

          default: scim_directory_sync_actor

        - `directory_id: string`

        - `workos_event_id: string`

        - `idp_connection_type: optional string or null`

      - `FederatedIdentityActor object`

        A federated external workload authenticated via a verified OIDC token.

        Carries the verified issuer, subject, and audience claims from the
        presented JWT.

        - `type: optional "federated_identity_actor"`

          default: federated_identity_actor

        - `issuer: string`

        - `subject: string`

        - `audience: optional array of string`

        - `ip_address: optional string or null`

        - `user_agent: optional string or null`

      - `FederatedActor object`

        An external identity asserted by a trusted provider — a cloud-provider
        gateway or a customer-registered federation issuer — acting without an
        Anthropic-provisioned account or service account.

        - `type: optional "federated_actor"`

          default: federated_actor

        - `provider: Aws or Azure or Gcp or Oidc`

          - `Aws object`

            Asserting party: the AWS account the organization is bound to.

            - `type: optional "aws"`

              default: aws

            - `account_id: string`

            - `signed_principal: string`

              The AWS-signed ARN of the IAM principal that requested the token.

          - `Azure object`

            Asserting party: the Azure subscription the organization is bound to.

            - `type: optional "azure"`

              default: azure

            - `subscription_id: string`

          - `Gcp object`

            Asserting party: the GCP project the organization is bound to.

            - `type: optional "gcp"`

              default: gcp

            - `project_number: string`

          - `Oidc object`

            Asserting party: a customer-registered OIDC federation issuer.

            - `type: optional "oidc"`

              default: oidc

            - `issuer: optional string or null`

              The federation issuer's URL. Null when the presented credential failed verification.

        - `ip_address: optional string or null`

        - `subject: optional string or null`

          The provider's verified identifier for the caller; its form depends on the provider.

        - `user_agent: optional string or null`

      - `AttestedDeviceActor object`

        An attested mobile device authenticated via Apple App Attest.

        - `type: optional "attested_device_actor"`

          default: attested_device_actor

        - `external_client_id: string`

        - `kid_hash: string`

        - `ip_address: optional string or null`

        - `user_agent: optional string or null`

    - `id: optional string`

      Unique identifier for the activity e.g. 'activity_abcd1234'

    - `created_at: optional string`

      When this activity occurred.

      format: date-time

    - `current_value: optional boolean or null`

      Setting value immediately after this write

    - `organization_id: optional string or null`

      Organization ID this activity is associated with

    - `organization_uuid: optional string or null`

      Organization UUID where the activity occurred. Null when the activity is not tied to an organization (for example, login and logout events or calls to the Compliance API).

    - `previous_value: optional boolean or null`

      Setting value immediately before this write

  - `ClaudeInsightsReportArchived object`

    A Smart Report was archived, hiding it from the organization's default report list, by an organization admin or by the delegate who ran it (a member the organization allowed to run reports on a limited scope).

    - `type: optional "claude_insights_report_archived"`

      default: claude_insights_report_archived

    - `actor: APIActor or UserActor or UnauthenticatedUserActor or 9 more`

      - `APIActor object`

        - `type: optional "api_actor"`

          default: api_actor

        - `api_key_id: string`

        - `ip_address: string`

        - `user_agent: string`

      - `UserActor object`

        - `type: optional "user_actor"`

          default: user_actor

        - `email_address: string`

          format: email

        - `ip_address: string`

        - `user_agent: string`

        - `user_id: string`

      - `UnauthenticatedUserActor object`

        - `type: optional "unauthenticated_user_actor"`

          default: unauthenticated_user_actor

        - `ip_address: string`

        - `user_agent: string`

        - `unauthenticated_email_address: optional string or null`

          format: email

      - `AnthropicActor object`

        - `type: optional "anthropic_actor"`

          default: anthropic_actor

        - `email_address: optional string or null`

          format: email

      - `SystemActor object`

        Automated background processing performed by Anthropic systems, acting
        without a user or customer credential.

        - `type: optional "system_actor"`

          default: system_actor

        - `service: optional string or null`

          Name of the automated process that performed the action, when known.

      - `AgentActor object`

        An agent acting under its own identity rather than a user's.

        - `type: optional "agent_actor"`

          default: agent_actor

        - `agent_id: string`

          The agent's ID, such as "cagt_01HX...".

      - `AdminAPIKeyActor object`

        - `type: optional "admin_api_key_actor"`

          default: admin_api_key_actor

        - `admin_api_key_id: string`

        - `ip_address: string`

        - `user_agent: string`

      - `ServiceAccountActor object`

        - `type: optional "service_account_actor"`

          default: service_account_actor

        - `ip_address: string`

        - `service_account_id: string`

        - `user_agent: string`

      - `ScimDirectorySyncActor object`

        - `type: optional "scim_directory_sync_actor"`

          default: scim_directory_sync_actor

        - `directory_id: string`

        - `workos_event_id: string`

        - `idp_connection_type: optional string or null`

      - `FederatedIdentityActor object`

        A federated external workload authenticated via a verified OIDC token.

        Carries the verified issuer, subject, and audience claims from the
        presented JWT.

        - `type: optional "federated_identity_actor"`

          default: federated_identity_actor

        - `issuer: string`

        - `subject: string`

        - `audience: optional array of string`

        - `ip_address: optional string or null`

        - `user_agent: optional string or null`

      - `FederatedActor object`

        An external identity asserted by a trusted provider — a cloud-provider
        gateway or a customer-registered federation issuer — acting without an
        Anthropic-provisioned account or service account.

        - `type: optional "federated_actor"`

          default: federated_actor

        - `provider: Aws or Azure or Gcp or Oidc`

          - `Aws object`

            Asserting party: the AWS account the organization is bound to.

            - `type: optional "aws"`

              default: aws

            - `account_id: string`

            - `signed_principal: string`

              The AWS-signed ARN of the IAM principal that requested the token.

          - `Azure object`

            Asserting party: the Azure subscription the organization is bound to.

            - `type: optional "azure"`

              default: azure

            - `subscription_id: string`

          - `Gcp object`

            Asserting party: the GCP project the organization is bound to.

            - `type: optional "gcp"`

              default: gcp

            - `project_number: string`

          - `Oidc object`

            Asserting party: a customer-registered OIDC federation issuer.

            - `type: optional "oidc"`

              default: oidc

            - `issuer: optional string or null`

              The federation issuer's URL. Null when the presented credential failed verification.

        - `ip_address: optional string or null`

        - `subject: optional string or null`

          The provider's verified identifier for the caller; its form depends on the provider.

        - `user_agent: optional string or null`

      - `AttestedDeviceActor object`

        An attested mobile device authenticated via Apple App Attest.

        - `type: optional "attested_device_actor"`

          default: attested_device_actor

        - `external_client_id: string`

        - `kid_hash: string`

        - `ip_address: optional string or null`

        - `user_agent: optional string or null`

    - `report_id: string`

      The report that was archived, e.g. "insr_01HX...".

    - `id: optional string`

      Unique identifier for the activity e.g. 'activity_abcd1234'

    - `created_at: optional string`

      When this activity occurred.

      format: date-time

    - `organization_id: optional string or null`

      Organization ID this activity is associated with

    - `organization_uuid: optional string or null`

      Organization UUID where the activity occurred. Null when the activity is not tied to an organization (for example, login and logout events or calls to the Compliance API).

  - `ClaudeInsightsReportAttributionViewed object`

    A Smart Report was viewed or downloaded with its usage findings attributed to individual, identified members of the organization (rather than in the default rendering, which identifies no member), one session it lists was inspected from that attributed rendering, or an organization admin was shown which members one of its recommendations suggests.

    - `type: optional "claude_insights_report_attribution_viewed"`

      default: claude_insights_report_attribution_viewed

    - `actor: APIActor or UserActor or UnauthenticatedUserActor or 9 more`

      - `APIActor object`

        - `type: optional "api_actor"`

          default: api_actor

        - `api_key_id: string`

        - `ip_address: string`

        - `user_agent: string`

      - `UserActor object`

        - `type: optional "user_actor"`

          default: user_actor

        - `email_address: string`

          format: email

        - `ip_address: string`

        - `user_agent: string`

        - `user_id: string`

      - `UnauthenticatedUserActor object`

        - `type: optional "unauthenticated_user_actor"`

          default: unauthenticated_user_actor

        - `ip_address: string`

        - `user_agent: string`

        - `unauthenticated_email_address: optional string or null`

          format: email

      - `AnthropicActor object`

        - `type: optional "anthropic_actor"`

          default: anthropic_actor

        - `email_address: optional string or null`

          format: email

      - `SystemActor object`

        Automated background processing performed by Anthropic systems, acting
        without a user or customer credential.

        - `type: optional "system_actor"`

          default: system_actor

        - `service: optional string or null`

          Name of the automated process that performed the action, when known.

      - `AgentActor object`

        An agent acting under its own identity rather than a user's.

        - `type: optional "agent_actor"`

          default: agent_actor

        - `agent_id: string`

          The agent's ID, such as "cagt_01HX...".

      - `AdminAPIKeyActor object`

        - `type: optional "admin_api_key_actor"`

          default: admin_api_key_actor

        - `admin_api_key_id: string`

        - `ip_address: string`

        - `user_agent: string`

      - `ServiceAccountActor object`

        - `type: optional "service_account_actor"`

          default: service_account_actor

        - `ip_address: string`

        - `service_account_id: string`

        - `user_agent: string`

      - `ScimDirectorySyncActor object`

        - `type: optional "scim_directory_sync_actor"`

          default: scim_directory_sync_actor

        - `directory_id: string`

        - `workos_event_id: string`

        - `idp_connection_type: optional string or null`

      - `FederatedIdentityActor object`

        A federated external workload authenticated via a verified OIDC token.

        Carries the verified issuer, subject, and audience claims from the
        presented JWT.

        - `type: optional "federated_identity_actor"`

          default: federated_identity_actor

        - `issuer: string`

        - `subject: string`

        - `audience: optional array of string`

        - `ip_address: optional string or null`

        - `user_agent: optional string or null`

      - `FederatedActor object`

        An external identity asserted by a trusted provider — a cloud-provider
        gateway or a customer-registered federation issuer — acting without an
        Anthropic-provisioned account or service account.

        - `type: optional "federated_actor"`

          default: federated_actor

        - `provider: Aws or Azure or Gcp or Oidc`

          - `Aws object`

            Asserting party: the AWS account the organization is bound to.

            - `type: optional "aws"`

              default: aws

            - `account_id: string`

            - `signed_principal: string`

              The AWS-signed ARN of the IAM principal that requested the token.

          - `Azure object`

            Asserting party: the Azure subscription the organization is bound to.

            - `type: optional "azure"`

              default: azure

            - `subscription_id: string`

          - `Gcp object`

            Asserting party: the GCP project the organization is bound to.

            - `type: optional "gcp"`

              default: gcp

            - `project_number: string`

          - `Oidc object`

            Asserting party: a customer-registered OIDC federation issuer.

            - `type: optional "oidc"`

              default: oidc

            - `issuer: optional string or null`

              The federation issuer's URL. Null when the presented credential failed verification.

        - `ip_address: optional string or null`

        - `subject: optional string or null`

          The provider's verified identifier for the caller; its form depends on the provider.

        - `user_agent: optional string or null`

      - `AttestedDeviceActor object`

        An attested mobile device authenticated via Apple App Attest.

        - `type: optional "attested_device_actor"`

          default: attested_device_actor

        - `external_client_id: string`

        - `kid_hash: string`

        - `ip_address: optional string or null`

        - `user_agent: optional string or null`

    - `report_id: string`

      The report that was viewed with attribution, e.g. "insr_01HX...".

    - `id: optional string`

      Unique identifier for the activity e.g. 'activity_abcd1234'

    - `admission_arm: optional "admin" or "delegate" or "share_recipient" or "unspecified" or null`

      How the member who viewed the attributed rendering was admitted: an organization admin, a delegate (a member allowed to run reports on a limited scope), or a member the report was shared with. Not set on events recorded before this field existed.

      - `"admin"`

      - `"delegate"`

      - `"share_recipient"`

      - `"unspecified"`

    - `created_at: optional string`

      When this activity occurred.

      format: date-time

    - `organization_id: optional string or null`

      Organization ID this activity is associated with

    - `organization_uuid: optional string or null`

      Organization UUID where the activity occurred. Null when the activity is not tied to an organization (for example, login and logout events or calls to the Compliance API).

  - `ClaudeInsightsReportDeleted object`

    An archived Smart Report was permanently deleted, by an organization admin or by the delegate who ran it (a member the organization allowed to run reports on a limited scope): its document was removed; purge_confirmed says whether it was also removed from the organization's report list.

    - `type: optional "claude_insights_report_deleted"`

      default: claude_insights_report_deleted

    - `actor: APIActor or UserActor or UnauthenticatedUserActor or 9 more`

      - `APIActor object`

        - `type: optional "api_actor"`

          default: api_actor

        - `api_key_id: string`

        - `ip_address: string`

        - `user_agent: string`

      - `UserActor object`

        - `type: optional "user_actor"`

          default: user_actor

        - `email_address: string`

          format: email

        - `ip_address: string`

        - `user_agent: string`

        - `user_id: string`

      - `UnauthenticatedUserActor object`

        - `type: optional "unauthenticated_user_actor"`

          default: unauthenticated_user_actor

        - `ip_address: string`

        - `user_agent: string`

        - `unauthenticated_email_address: optional string or null`

          format: email

      - `AnthropicActor object`

        - `type: optional "anthropic_actor"`

          default: anthropic_actor

        - `email_address: optional string or null`

          format: email

      - `SystemActor object`

        Automated background processing performed by Anthropic systems, acting
        without a user or customer credential.

        - `type: optional "system_actor"`

          default: system_actor

        - `service: optional string or null`

          Name of the automated process that performed the action, when known.

      - `AgentActor object`

        An agent acting under its own identity rather than a user's.

        - `type: optional "agent_actor"`

          default: agent_actor

        - `agent_id: string`

          The agent's ID, such as "cagt_01HX...".

      - `AdminAPIKeyActor object`

        - `type: optional "admin_api_key_actor"`

          default: admin_api_key_actor

        - `admin_api_key_id: string`

        - `ip_address: string`

        - `user_agent: string`

      - `ServiceAccountActor object`

        - `type: optional "service_account_actor"`

          default: service_account_actor

        - `ip_address: string`

        - `service_account_id: string`

        - `user_agent: string`

      - `ScimDirectorySyncActor object`

        - `type: optional "scim_directory_sync_actor"`

          default: scim_directory_sync_actor

        - `directory_id: string`

        - `workos_event_id: string`

        - `idp_connection_type: optional string or null`

      - `FederatedIdentityActor object`

        A federated external workload authenticated via a verified OIDC token.

        Carries the verified issuer, subject, and audience claims from the
        presented JWT.

        - `type: optional "federated_identity_actor"`

          default: federated_identity_actor

        - `issuer: string`

        - `subject: string`

        - `audience: optional array of string`

        - `ip_address: optional string or null`

        - `user_agent: optional string or null`

      - `FederatedActor object`

        An external identity asserted by a trusted provider — a cloud-provider
        gateway or a customer-registered federation issuer — acting without an
        Anthropic-provisioned account or service account.

        - `type: optional "federated_actor"`

          default: federated_actor

        - `provider: Aws or Azure or Gcp or Oidc`

          - `Aws object`

            Asserting party: the AWS account the organization is bound to.

            - `type: optional "aws"`

              default: aws

            - `account_id: string`

            - `signed_principal: string`

              The AWS-signed ARN of the IAM principal that requested the token.

          - `Azure object`

            Asserting party: the Azure subscription the organization is bound to.

            - `type: optional "azure"`

              default: azure

            - `subscription_id: string`

          - `Gcp object`

            Asserting party: the GCP project the organization is bound to.

            - `type: optional "gcp"`

              default: gcp

            - `project_number: string`

          - `Oidc object`

            Asserting party: a customer-registered OIDC federation issuer.

            - `type: optional "oidc"`

              default: oidc

            - `issuer: optional string or null`

              The federation issuer's URL. Null when the presented credential failed verification.

        - `ip_address: optional string or null`

        - `subject: optional string or null`

          The provider's verified identifier for the caller; its form depends on the provider.

        - `user_agent: optional string or null`

      - `AttestedDeviceActor object`

        An attested mobile device authenticated via Apple App Attest.

        - `type: optional "attested_device_actor"`

          default: attested_device_actor

        - `external_client_id: string`

        - `kid_hash: string`

        - `ip_address: optional string or null`

        - `user_agent: optional string or null`

    - `report_id: string`

      The report that was deleted, e.g. "insr_01HX...".

    - `id: optional string`

      Unique identifier for the activity e.g. 'activity_abcd1234'

    - `created_at: optional string`

      When this activity occurred.

      format: date-time

    - `organization_id: optional string or null`

      Organization ID this activity is associated with

    - `organization_uuid: optional string or null`

      Organization UUID where the activity occurred. Null when the activity is not tied to an organization (for example, login and logout events or calls to the Compliance API).

    - `purge_confirmed: optional boolean or null`

      Whether the report was also removed from the organization's report list. False means the report document was removed but the report was not removed from the list (for example it was unarchived at the same time), so it may still appear there until a later delete succeeds. Not set on events recorded before this field existed.

  - `ClaudeInsightsReportFeedbackSubmitted object`

    Feedback was submitted on a Smart Report by an organization admin, by the delegate who ran it (a member the organization allowed to run reports on a limited scope), or by a member it was shared with. The event records which report was rated, not the ratings themselves or the member's written comment.

    - `type: optional "claude_insights_report_feedback_submitted"`

      default: claude_insights_report_feedback_submitted

    - `actor: APIActor or UserActor or UnauthenticatedUserActor or 9 more`

      - `APIActor object`

        - `type: optional "api_actor"`

          default: api_actor

        - `api_key_id: string`

        - `ip_address: string`

        - `user_agent: string`

      - `UserActor object`

        - `type: optional "user_actor"`

          default: user_actor

        - `email_address: string`

          format: email

        - `ip_address: string`

        - `user_agent: string`

        - `user_id: string`

      - `UnauthenticatedUserActor object`

        - `type: optional "unauthenticated_user_actor"`

          default: unauthenticated_user_actor

        - `ip_address: string`

        - `user_agent: string`

        - `unauthenticated_email_address: optional string or null`

          format: email

      - `AnthropicActor object`

        - `type: optional "anthropic_actor"`

          default: anthropic_actor

        - `email_address: optional string or null`

          format: email

      - `SystemActor object`

        Automated background processing performed by Anthropic systems, acting
        without a user or customer credential.

        - `type: optional "system_actor"`

          default: system_actor

        - `service: optional string or null`

          Name of the automated process that performed the action, when known.

      - `AgentActor object`

        An agent acting under its own identity rather than a user's.

        - `type: optional "agent_actor"`

          default: agent_actor

        - `agent_id: string`

          The agent's ID, such as "cagt_01HX...".

      - `AdminAPIKeyActor object`

        - `type: optional "admin_api_key_actor"`

          default: admin_api_key_actor

        - `admin_api_key_id: string`

        - `ip_address: string`

        - `user_agent: string`

      - `ServiceAccountActor object`

        - `type: optional "service_account_actor"`

          default: service_account_actor

        - `ip_address: string`

        - `service_account_id: string`

        - `user_agent: string`

      - `ScimDirectorySyncActor object`

        - `type: optional "scim_directory_sync_actor"`

          default: scim_directory_sync_actor

        - `directory_id: string`

        - `workos_event_id: string`

        - `idp_connection_type: optional string or null`

      - `FederatedIdentityActor object`

        A federated external workload authenticated via a verified OIDC token.

        Carries the verified issuer, subject, and audience claims from the
        presented JWT.

        - `type: optional "federated_identity_actor"`

          default: federated_identity_actor

        - `issuer: string`

        - `subject: string`

        - `audience: optional array of string`

        - `ip_address: optional string or null`

        - `user_agent: optional string or null`

      - `FederatedActor object`

        An external identity asserted by a trusted provider — a cloud-provider
        gateway or a customer-registered federation issuer — acting without an
        Anthropic-provisioned account or service account.

        - `type: optional "federated_actor"`

          default: federated_actor

        - `provider: Aws or Azure or Gcp or Oidc`

          - `Aws object`

            Asserting party: the AWS account the organization is bound to.

            - `type: optional "aws"`

              default: aws

            - `account_id: string`

            - `signed_principal: string`

              The AWS-signed ARN of the IAM principal that requested the token.

          - `Azure object`

            Asserting party: the Azure subscription the organization is bound to.

            - `type: optional "azure"`

              default: azure

            - `subscription_id: string`

          - `Gcp object`

            Asserting party: the GCP project the organization is bound to.

            - `type: optional "gcp"`

              default: gcp

            - `project_number: string`

          - `Oidc object`

            Asserting party: a customer-registered OIDC federation issuer.

            - `type: optional "oidc"`

              default: oidc

            - `issuer: optional string or null`

              The federation issuer's URL. Null when the presented credential failed verification.

        - `ip_address: optional string or null`

        - `subject: optional string or null`

          The provider's verified identifier for the caller; its form depends on the provider.

        - `user_agent: optional string or null`

      - `AttestedDeviceActor object`

        An attested mobile device authenticated via Apple App Attest.

        - `type: optional "attested_device_actor"`

          default: attested_device_actor

        - `external_client_id: string`

        - `kid_hash: string`

        - `ip_address: optional string or null`

        - `user_agent: optional string or null`

    - `report_id: string`

      The report the feedback was submitted on, e.g. "insr_01HX...".

    - `id: optional string`

      Unique identifier for the activity e.g. 'activity_abcd1234'

    - `created_at: optional string`

      When this activity occurred.

      format: date-time

    - `organization_id: optional string or null`

      Organization ID this activity is associated with

    - `organization_uuid: optional string or null`

      Organization UUID where the activity occurred. Null when the activity is not tied to an organization (for example, login and logout events or calls to the Compliance API).

  - `ClaudeInsightsReportRenamed object`

    A Smart Report was renamed, by an organization admin or by the delegate who ran it (a member the organization allowed to run reports on a limited scope).

    - `type: optional "claude_insights_report_renamed"`

      default: claude_insights_report_renamed

    - `actor: APIActor or UserActor or UnauthenticatedUserActor or 9 more`

      - `APIActor object`

        - `type: optional "api_actor"`

          default: api_actor

        - `api_key_id: string`

        - `ip_address: string`

        - `user_agent: string`

      - `UserActor object`

        - `type: optional "user_actor"`

          default: user_actor

        - `email_address: string`

          format: email

        - `ip_address: string`

        - `user_agent: string`

        - `user_id: string`

      - `UnauthenticatedUserActor object`

        - `type: optional "unauthenticated_user_actor"`

          default: unauthenticated_user_actor

        - `ip_address: string`

        - `user_agent: string`

        - `unauthenticated_email_address: optional string or null`

          format: email

      - `AnthropicActor object`

        - `type: optional "anthropic_actor"`

          default: anthropic_actor

        - `email_address: optional string or null`

          format: email

      - `SystemActor object`

        Automated background processing performed by Anthropic systems, acting
        without a user or customer credential.

        - `type: optional "system_actor"`

          default: system_actor

        - `service: optional string or null`

          Name of the automated process that performed the action, when known.

      - `AgentActor object`

        An agent acting under its own identity rather than a user's.

        - `type: optional "agent_actor"`

          default: agent_actor

        - `agent_id: string`

          The agent's ID, such as "cagt_01HX...".

      - `AdminAPIKeyActor object`

        - `type: optional "admin_api_key_actor"`

          default: admin_api_key_actor

        - `admin_api_key_id: string`

        - `ip_address: string`

        - `user_agent: string`

      - `ServiceAccountActor object`

        - `type: optional "service_account_actor"`

          default: service_account_actor

        - `ip_address: string`

        - `service_account_id: string`

        - `user_agent: string`

      - `ScimDirectorySyncActor object`

        - `type: optional "scim_directory_sync_actor"`

          default: scim_directory_sync_actor

        - `directory_id: string`

        - `workos_event_id: string`

        - `idp_connection_type: optional string or null`

      - `FederatedIdentityActor object`

        A federated external workload authenticated via a verified OIDC token.

        Carries the verified issuer, subject, and audience claims from the
        presented JWT.

        - `type: optional "federated_identity_actor"`

          default: federated_identity_actor

        - `issuer: string`

        - `subject: string`

        - `audience: optional array of string`

        - `ip_address: optional string or null`

        - `user_agent: optional string or null`

      - `FederatedActor object`

        An external identity asserted by a trusted provider — a cloud-provider
        gateway or a customer-registered federation issuer — acting without an
        Anthropic-provisioned account or service account.

        - `type: optional "federated_actor"`

          default: federated_actor

        - `provider: Aws or Azure or Gcp or Oidc`

          - `Aws object`

            Asserting party: the AWS account the organization is bound to.

            - `type: optional "aws"`

              default: aws

            - `account_id: string`

            - `signed_principal: string`

              The AWS-signed ARN of the IAM principal that requested the token.

          - `Azure object`

            Asserting party: the Azure subscription the organization is bound to.

            - `type: optional "azure"`

              default: azure

            - `subscription_id: string`

          - `Gcp object`

            Asserting party: the GCP project the organization is bound to.

            - `type: optional "gcp"`

              default: gcp

            - `project_number: string`

          - `Oidc object`

            Asserting party: a customer-registered OIDC federation issuer.

            - `type: optional "oidc"`

              default: oidc

            - `issuer: optional string or null`

              The federation issuer's URL. Null when the presented credential failed verification.

        - `ip_address: optional string or null`

        - `subject: optional string or null`

          The provider's verified identifier for the caller; its form depends on the provider.

        - `user_agent: optional string or null`

      - `AttestedDeviceActor object`

        An attested mobile device authenticated via Apple App Attest.

        - `type: optional "attested_device_actor"`

          default: attested_device_actor

        - `external_client_id: string`

        - `kid_hash: string`

        - `ip_address: optional string or null`

        - `user_agent: optional string or null`

    - `report_id: string`

      The report that was renamed, e.g. "insr_01HX...".

    - `id: optional string`

      Unique identifier for the activity e.g. 'activity_abcd1234'

    - `created_at: optional string`

      When this activity occurred.

      format: date-time

    - `organization_id: optional string or null`

      Organization ID this activity is associated with

    - `organization_uuid: optional string or null`

      Organization UUID where the activity occurred. Null when the activity is not tied to an organization (for example, login and logout events or calls to the Compliance API).

  - `ClaudeInsightsReportSharingUpdated object`

    An organization admin, or the delegate who ran the report (a member the organization allowed to run reports on a limited scope), changed who a Smart Report is shared with: the organization members who may open the report by link, and whether they may open the rendering that attributes findings to individual members.

    - `type: optional "claude_insights_report_sharing_updated"`

      default: claude_insights_report_sharing_updated

    - `actor: APIActor or UserActor or UnauthenticatedUserActor or 9 more`

      - `APIActor object`

        - `type: optional "api_actor"`

          default: api_actor

        - `api_key_id: string`

        - `ip_address: string`

        - `user_agent: string`

      - `UserActor object`

        - `type: optional "user_actor"`

          default: user_actor

        - `email_address: string`

          format: email

        - `ip_address: string`

        - `user_agent: string`

        - `user_id: string`

      - `UnauthenticatedUserActor object`

        - `type: optional "unauthenticated_user_actor"`

          default: unauthenticated_user_actor

        - `ip_address: string`

        - `user_agent: string`

        - `unauthenticated_email_address: optional string or null`

          format: email

      - `AnthropicActor object`

        - `type: optional "anthropic_actor"`

          default: anthropic_actor

        - `email_address: optional string or null`

          format: email

      - `SystemActor object`

        Automated background processing performed by Anthropic systems, acting
        without a user or customer credential.

        - `type: optional "system_actor"`

          default: system_actor

        - `service: optional string or null`

          Name of the automated process that performed the action, when known.

      - `AgentActor object`

        An agent acting under its own identity rather than a user's.

        - `type: optional "agent_actor"`

          default: agent_actor

        - `agent_id: string`

          The agent's ID, such as "cagt_01HX...".

      - `AdminAPIKeyActor object`

        - `type: optional "admin_api_key_actor"`

          default: admin_api_key_actor

        - `admin_api_key_id: string`

        - `ip_address: string`

        - `user_agent: string`

      - `ServiceAccountActor object`

        - `type: optional "service_account_actor"`

          default: service_account_actor

        - `ip_address: string`

        - `service_account_id: string`

        - `user_agent: string`

      - `ScimDirectorySyncActor object`

        - `type: optional "scim_directory_sync_actor"`

          default: scim_directory_sync_actor

        - `directory_id: string`

        - `workos_event_id: string`

        - `idp_connection_type: optional string or null`

      - `FederatedIdentityActor object`

        A federated external workload authenticated via a verified OIDC token.

        Carries the verified issuer, subject, and audience claims from the
        presented JWT.

        - `type: optional "federated_identity_actor"`

          default: federated_identity_actor

        - `issuer: string`

        - `subject: string`

        - `audience: optional array of string`

        - `ip_address: optional string or null`

        - `user_agent: optional string or null`

      - `FederatedActor object`

        An external identity asserted by a trusted provider — a cloud-provider
        gateway or a customer-registered federation issuer — acting without an
        Anthropic-provisioned account or service account.

        - `type: optional "federated_actor"`

          default: federated_actor

        - `provider: Aws or Azure or Gcp or Oidc`

          - `Aws object`

            Asserting party: the AWS account the organization is bound to.

            - `type: optional "aws"`

              default: aws

            - `account_id: string`

            - `signed_principal: string`

              The AWS-signed ARN of the IAM principal that requested the token.

          - `Azure object`

            Asserting party: the Azure subscription the organization is bound to.

            - `type: optional "azure"`

              default: azure

            - `subscription_id: string`

          - `Gcp object`

            Asserting party: the GCP project the organization is bound to.

            - `type: optional "gcp"`

              default: gcp

            - `project_number: string`

          - `Oidc object`

            Asserting party: a customer-registered OIDC federation issuer.

            - `type: optional "oidc"`

              default: oidc

            - `issuer: optional string or null`

              The federation issuer's URL. Null when the presented credential failed verification.

        - `ip_address: optional string or null`

        - `subject: optional string or null`

          The provider's verified identifier for the caller; its form depends on the provider.

        - `user_agent: optional string or null`

      - `AttestedDeviceActor object`

        An attested mobile device authenticated via Apple App Attest.

        - `type: optional "attested_device_actor"`

          default: attested_device_actor

        - `external_client_id: string`

        - `kid_hash: string`

        - `ip_address: optional string or null`

        - `user_agent: optional string or null`

    - `attributed_view_allowed: boolean`

      Whether, after the change, the members the report is shared with may open the rendering that attributes findings to individual members.

    - `report_id: string`

      The report whose sharing was changed, e.g. "insr_01HX...".

    - `id: optional string`

      Unique identifier for the activity e.g. 'activity_abcd1234'

    - `added_account_ids: optional array of string`

      The members granted access by this change, e.g. "user_01HX...".

    - `created_at: optional string`

      When this activity occurred.

      format: date-time

    - `organization_id: optional string or null`

      Organization ID this activity is associated with

    - `organization_uuid: optional string or null`

      Organization UUID where the activity occurred. Null when the activity is not tied to an organization (for example, login and logout events or calls to the Compliance API).

    - `removed_account_ids: optional array of string`

      The members whose access was removed by this change, e.g. "user_01HX...".

  - `ClaudeInsightsReportTemplateCreated object`

    An organization admin saved a new Smart Reports template that reports can be started from.

    - `type: optional "claude_insights_report_template_created"`

      default: claude_insights_report_template_created

    - `actor: APIActor or UserActor or UnauthenticatedUserActor or 9 more`

      - `APIActor object`

        - `type: optional "api_actor"`

          default: api_actor

        - `api_key_id: string`

        - `ip_address: string`

        - `user_agent: string`

      - `UserActor object`

        - `type: optional "user_actor"`

          default: user_actor

        - `email_address: string`

          format: email

        - `ip_address: string`

        - `user_agent: string`

        - `user_id: string`

      - `UnauthenticatedUserActor object`

        - `type: optional "unauthenticated_user_actor"`

          default: unauthenticated_user_actor

        - `ip_address: string`

        - `user_agent: string`

        - `unauthenticated_email_address: optional string or null`

          format: email

      - `AnthropicActor object`

        - `type: optional "anthropic_actor"`

          default: anthropic_actor

        - `email_address: optional string or null`

          format: email

      - `SystemActor object`

        Automated background processing performed by Anthropic systems, acting
        without a user or customer credential.

        - `type: optional "system_actor"`

          default: system_actor

        - `service: optional string or null`

          Name of the automated process that performed the action, when known.

      - `AgentActor object`

        An agent acting under its own identity rather than a user's.

        - `type: optional "agent_actor"`

          default: agent_actor

        - `agent_id: string`

          The agent's ID, such as "cagt_01HX...".

      - `AdminAPIKeyActor object`

        - `type: optional "admin_api_key_actor"`

          default: admin_api_key_actor

        - `admin_api_key_id: string`

        - `ip_address: string`

        - `user_agent: string`

      - `ServiceAccountActor object`

        - `type: optional "service_account_actor"`

          default: service_account_actor

        - `ip_address: string`

        - `service_account_id: string`

        - `user_agent: string`

      - `ScimDirectorySyncActor object`

        - `type: optional "scim_directory_sync_actor"`

          default: scim_directory_sync_actor

        - `directory_id: string`

        - `workos_event_id: string`

        - `idp_connection_type: optional string or null`

      - `FederatedIdentityActor object`

        A federated external workload authenticated via a verified OIDC token.

        Carries the verified issuer, subject, and audience claims from the
        presented JWT.

        - `type: optional "federated_identity_actor"`

          default: federated_identity_actor

        - `issuer: string`

        - `subject: string`

        - `audience: optional array of string`

        - `ip_address: optional string or null`

        - `user_agent: optional string or null`

      - `FederatedActor object`

        An external identity asserted by a trusted provider — a cloud-provider
        gateway or a customer-registered federation issuer — acting without an
        Anthropic-provisioned account or service account.

        - `type: optional "federated_actor"`

          default: federated_actor

        - `provider: Aws or Azure or Gcp or Oidc`

          - `Aws object`

            Asserting party: the AWS account the organization is bound to.

            - `type: optional "aws"`

              default: aws

            - `account_id: string`

            - `signed_principal: string`

              The AWS-signed ARN of the IAM principal that requested the token.

          - `Azure object`

            Asserting party: the Azure subscription the organization is bound to.

            - `type: optional "azure"`

              default: azure

            - `subscription_id: string`

          - `Gcp object`

            Asserting party: the GCP project the organization is bound to.

            - `type: optional "gcp"`

              default: gcp

            - `project_number: string`

          - `Oidc object`

            Asserting party: a customer-registered OIDC federation issuer.

            - `type: optional "oidc"`

              default: oidc

            - `issuer: optional string or null`

              The federation issuer's URL. Null when the presented credential failed verification.

        - `ip_address: optional string or null`

        - `subject: optional string or null`

          The provider's verified identifier for the caller; its form depends on the provider.

        - `user_agent: optional string or null`

      - `AttestedDeviceActor object`

        An attested mobile device authenticated via Apple App Attest.

        - `type: optional "attested_device_actor"`

          default: attested_device_actor

        - `external_client_id: string`

        - `kid_hash: string`

        - `ip_address: optional string or null`

        - `user_agent: optional string or null`

    - `template_id: string`

      The template that was created, e.g. "itpl_01HX...".

    - `id: optional string`

      Unique identifier for the activity e.g. 'activity_abcd1234'

    - `created_at: optional string`

      When this activity occurred.

      format: date-time

    - `organization_id: optional string or null`

      Organization ID this activity is associated with

    - `organization_uuid: optional string or null`

      Organization UUID where the activity occurred. Null when the activity is not tied to an organization (for example, login and logout events or calls to the Compliance API).

  - `ClaudeInsightsReportTemplateDeleted object`

    An organization admin permanently deleted one of the organization's Smart Reports templates; reports already started from it are kept.

    - `type: optional "claude_insights_report_template_deleted"`

      default: claude_insights_report_template_deleted

    - `actor: APIActor or UserActor or UnauthenticatedUserActor or 9 more`

      - `APIActor object`

        - `type: optional "api_actor"`

          default: api_actor

        - `api_key_id: string`

        - `ip_address: string`

        - `user_agent: string`

      - `UserActor object`

        - `type: optional "user_actor"`

          default: user_actor

        - `email_address: string`

          format: email

        - `ip_address: string`

        - `user_agent: string`

        - `user_id: string`

      - `UnauthenticatedUserActor object`

        - `type: optional "unauthenticated_user_actor"`

          default: unauthenticated_user_actor

        - `ip_address: string`

        - `user_agent: string`

        - `unauthenticated_email_address: optional string or null`

          format: email

      - `AnthropicActor object`

        - `type: optional "anthropic_actor"`

          default: anthropic_actor

        - `email_address: optional string or null`

          format: email

      - `SystemActor object`

        Automated background processing performed by Anthropic systems, acting
        without a user or customer credential.

        - `type: optional "system_actor"`

          default: system_actor

        - `service: optional string or null`

          Name of the automated process that performed the action, when known.

      - `AgentActor object`

        An agent acting under its own identity rather than a user's.

        - `type: optional "agent_actor"`

          default: agent_actor

        - `agent_id: string`

          The agent's ID, such as "cagt_01HX...".

      - `AdminAPIKeyActor object`

        - `type: optional "admin_api_key_actor"`

          default: admin_api_key_actor

        - `admin_api_key_id: string`

        - `ip_address: string`

        - `user_agent: string`

      - `ServiceAccountActor object`

        - `type: optional "service_account_actor"`

          default: service_account_actor

        - `ip_address: string`

        - `service_account_id: string`

        - `user_agent: string`

      - `ScimDirectorySyncActor object`

        - `type: optional "scim_directory_sync_actor"`

          default: scim_directory_sync_actor

        - `directory_id: string`

        - `workos_event_id: string`

        - `idp_connection_type: optional string or null`

      - `FederatedIdentityActor object`

        A federated external workload authenticated via a verified OIDC token.

        Carries the verified issuer, subject, and audience claims from the
        presented JWT.

        - `type: optional "federated_identity_actor"`

          default: federated_identity_actor

        - `issuer: string`

        - `subject: string`

        - `audience: optional array of string`

        - `ip_address: optional string or null`

        - `user_agent: optional string or null`

      - `FederatedActor object`

        An external identity asserted by a trusted provider — a cloud-provider
        gateway or a customer-registered federation issuer — acting without an
        Anthropic-provisioned account or service account.

        - `type: optional "federated_actor"`

          default: federated_actor

        - `provider: Aws or Azure or Gcp or Oidc`

          - `Aws object`

            Asserting party: the AWS account the organization is bound to.

            - `type: optional "aws"`

              default: aws

            - `account_id: string`

            - `signed_principal: string`

              The AWS-signed ARN of the IAM principal that requested the token.

          - `Azure object`

            Asserting party: the Azure subscription the organization is bound to.

            - `type: optional "azure"`

              default: azure

            - `subscription_id: string`

          - `Gcp object`

            Asserting party: the GCP project the organization is bound to.

            - `type: optional "gcp"`

              default: gcp

            - `project_number: string`

          - `Oidc object`

            Asserting party: a customer-registered OIDC federation issuer.

            - `type: optional "oidc"`

              default: oidc

            - `issuer: optional string or null`

              The federation issuer's URL. Null when the presented credential failed verification.

        - `ip_address: optional string or null`

        - `subject: optional string or null`

          The provider's verified identifier for the caller; its form depends on the provider.

        - `user_agent: optional string or null`

      - `AttestedDeviceActor object`

        An attested mobile device authenticated via Apple App Attest.

        - `type: optional "attested_device_actor"`

          default: attested_device_actor

        - `external_client_id: string`

        - `kid_hash: string`

        - `ip_address: optional string or null`

        - `user_agent: optional string or null`

    - `template_id: string`

      The template that was deleted, e.g. "itpl_01HX...".

    - `id: optional string`

      Unique identifier for the activity e.g. 'activity_abcd1234'

    - `created_at: optional string`

      When this activity occurred.

      format: date-time

    - `organization_id: optional string or null`

      Organization ID this activity is associated with

    - `organization_uuid: optional string or null`

      Organization UUID where the activity occurred. Null when the activity is not tied to an organization (for example, login and logout events or calls to the Compliance API).

  - `ClaudeInsightsReportTemplateUpdated object`

    An organization admin saved changes to one of the organization's Smart Reports templates.

    - `type: optional "claude_insights_report_template_updated"`

      default: claude_insights_report_template_updated

    - `actor: APIActor or UserActor or UnauthenticatedUserActor or 9 more`

      - `APIActor object`

        - `type: optional "api_actor"`

          default: api_actor

        - `api_key_id: string`

        - `ip_address: string`

        - `user_agent: string`

      - `UserActor object`

        - `type: optional "user_actor"`

          default: user_actor

        - `email_address: string`

          format: email

        - `ip_address: string`

        - `user_agent: string`

        - `user_id: string`

      - `UnauthenticatedUserActor object`

        - `type: optional "unauthenticated_user_actor"`

          default: unauthenticated_user_actor

        - `ip_address: string`

        - `user_agent: string`

        - `unauthenticated_email_address: optional string or null`

          format: email

      - `AnthropicActor object`

        - `type: optional "anthropic_actor"`

          default: anthropic_actor

        - `email_address: optional string or null`

          format: email

      - `SystemActor object`

        Automated background processing performed by Anthropic systems, acting
        without a user or customer credential.

        - `type: optional "system_actor"`

          default: system_actor

        - `service: optional string or null`

          Name of the automated process that performed the action, when known.

      - `AgentActor object`

        An agent acting under its own identity rather than a user's.

        - `type: optional "agent_actor"`

          default: agent_actor

        - `agent_id: string`

          The agent's ID, such as "cagt_01HX...".

      - `AdminAPIKeyActor object`

        - `type: optional "admin_api_key_actor"`

          default: admin_api_key_actor

        - `admin_api_key_id: string`

        - `ip_address: string`

        - `user_agent: string`

      - `ServiceAccountActor object`

        - `type: optional "service_account_actor"`

          default: service_account_actor

        - `ip_address: string`

        - `service_account_id: string`

        - `user_agent: string`

      - `ScimDirectorySyncActor object`

        - `type: optional "scim_directory_sync_actor"`

          default: scim_directory_sync_actor

        - `directory_id: string`

        - `workos_event_id: string`

        - `idp_connection_type: optional string or null`

      - `FederatedIdentityActor object`

        A federated external workload authenticated via a verified OIDC token.

        Carries the verified issuer, subject, and audience claims from the
        presented JWT.

        - `type: optional "federated_identity_actor"`

          default: federated_identity_actor

        - `issuer: string`

        - `subject: string`

        - `audience: optional array of string`

        - `ip_address: optional string or null`

        - `user_agent: optional string or null`

      - `FederatedActor object`

        An external identity asserted by a trusted provider — a cloud-provider
        gateway or a customer-registered federation issuer — acting without an
        Anthropic-provisioned account or service account.

        - `type: optional "federated_actor"`

          default: federated_actor

        - `provider: Aws or Azure or Gcp or Oidc`

          - `Aws object`

            Asserting party: the AWS account the organization is bound to.

            - `type: optional "aws"`

              default: aws

            - `account_id: string`

            - `signed_principal: string`

              The AWS-signed ARN of the IAM principal that requested the token.

          - `Azure object`

            Asserting party: the Azure subscription the organization is bound to.

            - `type: optional "azure"`

              default: azure

            - `subscription_id: string`

          - `Gcp object`

            Asserting party: the GCP project the organization is bound to.

            - `type: optional "gcp"`

              default: gcp

            - `project_number: string`

          - `Oidc object`

            Asserting party: a customer-registered OIDC federation issuer.

            - `type: optional "oidc"`

              default: oidc

            - `issuer: optional string or null`

              The federation issuer's URL. Null when the presented credential failed verification.

        - `ip_address: optional string or null`

        - `subject: optional string or null`

          The provider's verified identifier for the caller; its form depends on the provider.

        - `user_agent: optional string or null`

      - `AttestedDeviceActor object`

        An attested mobile device authenticated via Apple App Attest.

        - `type: optional "attested_device_actor"`

          default: attested_device_actor

        - `external_client_id: string`

        - `kid_hash: string`

        - `ip_address: optional string or null`

        - `user_agent: optional string or null`

    - `template_id: string`

      The template that was changed, e.g. "itpl_01HX...".

    - `version: number`

      The template's version number after this save: its first save is version 1, and each later save adds one.

    - `id: optional string`

      Unique identifier for the activity e.g. 'activity_abcd1234'

    - `created_at: optional string`

      When this activity occurred.

      format: date-time

    - `organization_id: optional string or null`

      Organization ID this activity is associated with

    - `organization_uuid: optional string or null`

      Organization UUID where the activity occurred. Null when the activity is not tied to an organization (for example, login and logout events or calls to the Compliance API).

  - `ClaudeInsightsReportTriggered object`

    A Smart Report was triggered by an organization admin, or by a delegate: a member the organization allowed to run reports on a limited scope. A Smart Report is an aggregate analysis of the organization's usage over a date range, optionally scoped to one or more directory groups, to a directory attribute's values, or to product surfaces.

    - `type: optional "claude_insights_report_triggered"`

      default: claude_insights_report_triggered

    - `actor: APIActor or UserActor or UnauthenticatedUserActor or 9 more`

      - `APIActor object`

        - `type: optional "api_actor"`

          default: api_actor

        - `api_key_id: string`

        - `ip_address: string`

        - `user_agent: string`

      - `UserActor object`

        - `type: optional "user_actor"`

          default: user_actor

        - `email_address: string`

          format: email

        - `ip_address: string`

        - `user_agent: string`

        - `user_id: string`

      - `UnauthenticatedUserActor object`

        - `type: optional "unauthenticated_user_actor"`

          default: unauthenticated_user_actor

        - `ip_address: string`

        - `user_agent: string`

        - `unauthenticated_email_address: optional string or null`

          format: email

      - `AnthropicActor object`

        - `type: optional "anthropic_actor"`

          default: anthropic_actor

        - `email_address: optional string or null`

          format: email

      - `SystemActor object`

        Automated background processing performed by Anthropic systems, acting
        without a user or customer credential.

        - `type: optional "system_actor"`

          default: system_actor

        - `service: optional string or null`

          Name of the automated process that performed the action, when known.

      - `AgentActor object`

        An agent acting under its own identity rather than a user's.

        - `type: optional "agent_actor"`

          default: agent_actor

        - `agent_id: string`

          The agent's ID, such as "cagt_01HX...".

      - `AdminAPIKeyActor object`

        - `type: optional "admin_api_key_actor"`

          default: admin_api_key_actor

        - `admin_api_key_id: string`

        - `ip_address: string`

        - `user_agent: string`

      - `ServiceAccountActor object`

        - `type: optional "service_account_actor"`

          default: service_account_actor

        - `ip_address: string`

        - `service_account_id: string`

        - `user_agent: string`

      - `ScimDirectorySyncActor object`

        - `type: optional "scim_directory_sync_actor"`

          default: scim_directory_sync_actor

        - `directory_id: string`

        - `workos_event_id: string`

        - `idp_connection_type: optional string or null`

      - `FederatedIdentityActor object`

        A federated external workload authenticated via a verified OIDC token.

        Carries the verified issuer, subject, and audience claims from the
        presented JWT.

        - `type: optional "federated_identity_actor"`

          default: federated_identity_actor

        - `issuer: string`

        - `subject: string`

        - `audience: optional array of string`

        - `ip_address: optional string or null`

        - `user_agent: optional string or null`

      - `FederatedActor object`

        An external identity asserted by a trusted provider — a cloud-provider
        gateway or a customer-registered federation issuer — acting without an
        Anthropic-provisioned account or service account.

        - `type: optional "federated_actor"`

          default: federated_actor

        - `provider: Aws or Azure or Gcp or Oidc`

          - `Aws object`

            Asserting party: the AWS account the organization is bound to.

            - `type: optional "aws"`

              default: aws

            - `account_id: string`

            - `signed_principal: string`

              The AWS-signed ARN of the IAM principal that requested the token.

          - `Azure object`

            Asserting party: the Azure subscription the organization is bound to.

            - `type: optional "azure"`

              default: azure

            - `subscription_id: string`

          - `Gcp object`

            Asserting party: the GCP project the organization is bound to.

            - `type: optional "gcp"`

              default: gcp

            - `project_number: string`

          - `Oidc object`

            Asserting party: a customer-registered OIDC federation issuer.

            - `type: optional "oidc"`

              default: oidc

            - `issuer: optional string or null`

              The federation issuer's URL. Null when the presented credential failed verification.

        - `ip_address: optional string or null`

        - `subject: optional string or null`

          The provider's verified identifier for the caller; its form depends on the provider.

        - `user_agent: optional string or null`

      - `AttestedDeviceActor object`

        An attested mobile device authenticated via Apple App Attest.

        - `type: optional "attested_device_actor"`

          default: attested_device_actor

        - `external_client_id: string`

        - `kid_hash: string`

        - `ip_address: optional string or null`

        - `user_agent: optional string or null`

    - `report_id: string`

      The report that was triggered, e.g. "insr_01HX...".

    - `id: optional string`

      Unique identifier for the activity e.g. 'activity_abcd1234'

    - `admission_arm: optional "admin" or "delegate" or "unspecified" or null`

      How the member who triggered the report was admitted: an organization admin or a delegate. Not set on events recorded before this field existed.

      - `"admin"`

      - `"delegate"`

      - `"unspecified"`

    - `created_at: optional string`

      When this activity occurred.

      format: date-time

    - `end_date: optional string or null`

      Last day (ISO 8601 date) of the date range the report covers, when specified.

    - `organization_id: optional string or null`

      Organization ID this activity is associated with

    - `organization_uuid: optional string or null`

      Organization UUID where the activity occurred. Null when the activity is not tied to an organization (for example, login and logout events or calls to the Compliance API).

    - `products: optional array of string`

      Product surfaces the report was scoped to, for example "chat", "cc" (Claude Code) or "cowork". Empty when the report covers all products.

    - `requester_account_id: optional string or null`

      The member who triggered the report, e.g. "user_01HX...". Not set on events recorded before this field existed.

    - `resolved_population: optional number or null`

      How many accounts the directory listed under the selected groups or attribute values when the report was triggered. Not set for a report covering the whole organization, nor on events recorded before this field existed.

    - `scim_group_ids: optional array of string`

      Directory groups the report was scoped to. Empty when the report covers the whole organization.

    - `scope_attribute: optional string or null`

      Directory attribute ("department" / "cost_center") the report was scoped to. Unset when the report is not attribute-scoped.

    - `scope_attribute_values: optional array of string`

      The selected values of that attribute as the directory carries them (customer directory text). Empty when the report is not attribute-scoped.

    - `scope_kind: optional "attribute" or "groups" or "unspecified" or "whole_organization" or null`

      What the report's population was scoped to. Not set on events recorded before this field existed.

      - `"attribute"`

      - `"groups"`

      - `"unspecified"`

      - `"whole_organization"`

    - `start_date: optional string or null`

      First day (ISO 8601 date) of the date range the report covers, when specified.

  - `ClaudeInsightsReportUnarchived object`

    An archived Smart Report was restored to the organization's default report list, by an organization admin or by the delegate who ran it (a member the organization allowed to run reports on a limited scope).

    - `type: optional "claude_insights_report_unarchived"`

      default: claude_insights_report_unarchived

    - `actor: APIActor or UserActor or UnauthenticatedUserActor or 9 more`

      - `APIActor object`

        - `type: optional "api_actor"`

          default: api_actor

        - `api_key_id: string`

        - `ip_address: string`

        - `user_agent: string`

      - `UserActor object`

        - `type: optional "user_actor"`

          default: user_actor

        - `email_address: string`

          format: email

        - `ip_address: string`

        - `user_agent: string`

        - `user_id: string`

      - `UnauthenticatedUserActor object`

        - `type: optional "unauthenticated_user_actor"`

          default: unauthenticated_user_actor

        - `ip_address: string`

        - `user_agent: string`

        - `unauthenticated_email_address: optional string or null`

          format: email

      - `AnthropicActor object`

        - `type: optional "anthropic_actor"`

          default: anthropic_actor

        - `email_address: optional string or null`

          format: email

      - `SystemActor object`

        Automated background processing performed by Anthropic systems, acting
        without a user or customer credential.

        - `type: optional "system_actor"`

          default: system_actor

        - `service: optional string or null`

          Name of the automated process that performed the action, when known.

      - `AgentActor object`

        An agent acting under its own identity rather than a user's.

        - `type: optional "agent_actor"`

          default: agent_actor

        - `agent_id: string`

          The agent's ID, such as "cagt_01HX...".

      - `AdminAPIKeyActor object`

        - `type: optional "admin_api_key_actor"`

          default: admin_api_key_actor

        - `admin_api_key_id: string`

        - `ip_address: string`

        - `user_agent: string`

      - `ServiceAccountActor object`

        - `type: optional "service_account_actor"`

          default: service_account_actor

        - `ip_address: string`

        - `service_account_id: string`

        - `user_agent: string`

      - `ScimDirectorySyncActor object`

        - `type: optional "scim_directory_sync_actor"`

          default: scim_directory_sync_actor

        - `directory_id: string`

        - `workos_event_id: string`

        - `idp_connection_type: optional string or null`

      - `FederatedIdentityActor object`

        A federated external workload authenticated via a verified OIDC token.

        Carries the verified issuer, subject, and audience claims from the
        presented JWT.

        - `type: optional "federated_identity_actor"`

          default: federated_identity_actor

        - `issuer: string`

        - `subject: string`

        - `audience: optional array of string`

        - `ip_address: optional string or null`

        - `user_agent: optional string or null`

      - `FederatedActor object`

        An external identity asserted by a trusted provider — a cloud-provider
        gateway or a customer-registered federation issuer — acting without an
        Anthropic-provisioned account or service account.

        - `type: optional "federated_actor"`

          default: federated_actor

        - `provider: Aws or Azure or Gcp or Oidc`

          - `Aws object`

            Asserting party: the AWS account the organization is bound to.

            - `type: optional "aws"`

              default: aws

            - `account_id: string`

            - `signed_principal: string`

              The AWS-signed ARN of the IAM principal that requested the token.

          - `Azure object`

            Asserting party: the Azure subscription the organization is bound to.

            - `type: optional "azure"`

              default: azure

            - `subscription_id: string`

          - `Gcp object`

            Asserting party: the GCP project the organization is bound to.

            - `type: optional "gcp"`

              default: gcp

            - `project_number: string`

          - `Oidc object`

            Asserting party: a customer-registered OIDC federation issuer.

            - `type: optional "oidc"`

              default: oidc

            - `issuer: optional string or null`

              The federation issuer's URL. Null when the presented credential failed verification.

        - `ip_address: optional string or null`

        - `subject: optional string or null`

          The provider's verified identifier for the caller; its form depends on the provider.

        - `user_agent: optional string or null`

      - `AttestedDeviceActor object`

        An attested mobile device authenticated via Apple App Attest.

        - `type: optional "attested_device_actor"`

          default: attested_device_actor

        - `external_client_id: string`

        - `kid_hash: string`

        - `ip_address: optional string or null`

        - `user_agent: optional string or null`

    - `report_id: string`

      The report that was restored, e.g. "insr_01HX...".

    - `id: optional string`

      Unique identifier for the activity e.g. 'activity_abcd1234'

    - `created_at: optional string`

      When this activity occurred.

      format: date-time

    - `organization_id: optional string or null`

      Organization ID this activity is associated with

    - `organization_uuid: optional string or null`

      Organization UUID where the activity occurred. Null when the activity is not tied to an organization (for example, login and logout events or calls to the Compliance API).

  - `ClaudeInsightsReportViewed object`

    A Smart Report was viewed or downloaded in its default rendering, which identifies no member of the organization (viewing or downloading the rendering that attributes findings to individual members is recorded as a separate activity).

    - `type: optional "claude_insights_report_viewed"`

      default: claude_insights_report_viewed

    - `actor: APIActor or UserActor or UnauthenticatedUserActor or 9 more`

      - `APIActor object`

        - `type: optional "api_actor"`

          default: api_actor

        - `api_key_id: string`

        - `ip_address: string`

        - `user_agent: string`

      - `UserActor object`

        - `type: optional "user_actor"`

          default: user_actor

        - `email_address: string`

          format: email

        - `ip_address: string`

        - `user_agent: string`

        - `user_id: string`

      - `UnauthenticatedUserActor object`

        - `type: optional "unauthenticated_user_actor"`

          default: unauthenticated_user_actor

        - `ip_address: string`

        - `user_agent: string`

        - `unauthenticated_email_address: optional string or null`

          format: email

      - `AnthropicActor object`

        - `type: optional "anthropic_actor"`

          default: anthropic_actor

        - `email_address: optional string or null`

          format: email

      - `SystemActor object`

        Automated background processing performed by Anthropic systems, acting
        without a user or customer credential.

        - `type: optional "system_actor"`

          default: system_actor

        - `service: optional string or null`

          Name of the automated process that performed the action, when known.

      - `AgentActor object`

        An agent acting under its own identity rather than a user's.

        - `type: optional "agent_actor"`

          default: agent_actor

        - `agent_id: string`

          The agent's ID, such as "cagt_01HX...".

      - `AdminAPIKeyActor object`

        - `type: optional "admin_api_key_actor"`

          default: admin_api_key_actor

        - `admin_api_key_id: string`

        - `ip_address: string`

        - `user_agent: string`

      - `ServiceAccountActor object`

        - `type: optional "service_account_actor"`

          default: service_account_actor

        - `ip_address: string`

        - `service_account_id: string`

        - `user_agent: string`

      - `ScimDirectorySyncActor object`

        - `type: optional "scim_directory_sync_actor"`

          default: scim_directory_sync_actor

        - `directory_id: string`

        - `workos_event_id: string`

        - `idp_connection_type: optional string or null`

      - `FederatedIdentityActor object`

        A federated external workload authenticated via a verified OIDC token.

        Carries the verified issuer, subject, and audience claims from the
        presented JWT.

        - `type: optional "federated_identity_actor"`

          default: federated_identity_actor

        - `issuer: string`

        - `subject: string`

        - `audience: optional array of string`

        - `ip_address: optional string or null`

        - `user_agent: optional string or null`

      - `FederatedActor object`

        An external identity asserted by a trusted provider — a cloud-provider
        gateway or a customer-registered federation issuer — acting without an
        Anthropic-provisioned account or service account.

        - `type: optional "federated_actor"`

          default: federated_actor

        - `provider: Aws or Azure or Gcp or Oidc`

          - `Aws object`

            Asserting party: the AWS account the organization is bound to.

            - `type: optional "aws"`

              default: aws

            - `account_id: string`

            - `signed_principal: string`

              The AWS-signed ARN of the IAM principal that requested the token.

          - `Azure object`

            Asserting party: the Azure subscription the organization is bound to.

            - `type: optional "azure"`

              default: azure

            - `subscription_id: string`

          - `Gcp object`

            Asserting party: the GCP project the organization is bound to.

            - `type: optional "gcp"`

              default: gcp

            - `project_number: string`

          - `Oidc object`

            Asserting party: a customer-registered OIDC federation issuer.

            - `type: optional "oidc"`

              default: oidc

            - `issuer: optional string or null`

              The federation issuer's URL. Null when the presented credential failed verification.

        - `ip_address: optional string or null`

        - `subject: optional string or null`

          The provider's verified identifier for the caller; its form depends on the provider.

        - `user_agent: optional string or null`

      - `AttestedDeviceActor object`

        An attested mobile device authenticated via Apple App Attest.

        - `type: optional "attested_device_actor"`

          default: attested_device_actor

        - `external_client_id: string`

        - `kid_hash: string`

        - `ip_address: optional string or null`

        - `user_agent: optional string or null`

    - `report_id: string`

      The report that was viewed, e.g. "insr_01HX...".

    - `id: optional string`

      Unique identifier for the activity e.g. 'activity_abcd1234'

    - `admission_arm: optional "admin" or "delegate" or "share_recipient" or "unspecified" or null`

      How the member who viewed the report was admitted: an organization admin, a delegate (a member allowed to run reports on a limited scope), or a member the report was shared with.

      - `"admin"`

      - `"delegate"`

      - `"share_recipient"`

      - `"unspecified"`

    - `created_at: optional string`

      When this activity occurred.

      format: date-time

    - `organization_id: optional string or null`

      Organization ID this activity is associated with

    - `organization_uuid: optional string or null`

      Organization UUID where the activity occurred. Null when the activity is not tied to an organization (for example, login and logout events or calls to the Compliance API).

  - `ClaudeInsightsResourceAccessUpdated object`

    Which directory groups, or which values of one directory attribute, a member may run Smart Reports on (the member's delegated scope) changed: an organization admin set or revoked it, or Smart Reports itself (a system actor) revoked it when the member left the organization.

    - `type: optional "claude_insights_resource_access_updated"`

      default: claude_insights_resource_access_updated

    - `account_id: string`

      The member whose delegated scope changed, e.g. "user_01HX...".

    - `actor: APIActor or UserActor or UnauthenticatedUserActor or 9 more`

      - `APIActor object`

        - `type: optional "api_actor"`

          default: api_actor

        - `api_key_id: string`

        - `ip_address: string`

        - `user_agent: string`

      - `UserActor object`

        - `type: optional "user_actor"`

          default: user_actor

        - `email_address: string`

          format: email

        - `ip_address: string`

        - `user_agent: string`

        - `user_id: string`

      - `UnauthenticatedUserActor object`

        - `type: optional "unauthenticated_user_actor"`

          default: unauthenticated_user_actor

        - `ip_address: string`

        - `user_agent: string`

        - `unauthenticated_email_address: optional string or null`

          format: email

      - `AnthropicActor object`

        - `type: optional "anthropic_actor"`

          default: anthropic_actor

        - `email_address: optional string or null`

          format: email

      - `SystemActor object`

        Automated background processing performed by Anthropic systems, acting
        without a user or customer credential.

        - `type: optional "system_actor"`

          default: system_actor

        - `service: optional string or null`

          Name of the automated process that performed the action, when known.

      - `AgentActor object`

        An agent acting under its own identity rather than a user's.

        - `type: optional "agent_actor"`

          default: agent_actor

        - `agent_id: string`

          The agent's ID, such as "cagt_01HX...".

      - `AdminAPIKeyActor object`

        - `type: optional "admin_api_key_actor"`

          default: admin_api_key_actor

        - `admin_api_key_id: string`

        - `ip_address: string`

        - `user_agent: string`

      - `ServiceAccountActor object`

        - `type: optional "service_account_actor"`

          default: service_account_actor

        - `ip_address: string`

        - `service_account_id: string`

        - `user_agent: string`

      - `ScimDirectorySyncActor object`

        - `type: optional "scim_directory_sync_actor"`

          default: scim_directory_sync_actor

        - `directory_id: string`

        - `workos_event_id: string`

        - `idp_connection_type: optional string or null`

      - `FederatedIdentityActor object`

        A federated external workload authenticated via a verified OIDC token.

        Carries the verified issuer, subject, and audience claims from the
        presented JWT.

        - `type: optional "federated_identity_actor"`

          default: federated_identity_actor

        - `issuer: string`

        - `subject: string`

        - `audience: optional array of string`

        - `ip_address: optional string or null`

        - `user_agent: optional string or null`

      - `FederatedActor object`

        An external identity asserted by a trusted provider — a cloud-provider
        gateway or a customer-registered federation issuer — acting without an
        Anthropic-provisioned account or service account.

        - `type: optional "federated_actor"`

          default: federated_actor

        - `provider: Aws or Azure or Gcp or Oidc`

          - `Aws object`

            Asserting party: the AWS account the organization is bound to.

            - `type: optional "aws"`

              default: aws

            - `account_id: string`

            - `signed_principal: string`

              The AWS-signed ARN of the IAM principal that requested the token.

          - `Azure object`

            Asserting party: the Azure subscription the organization is bound to.

            - `type: optional "azure"`

              default: azure

            - `subscription_id: string`

          - `Gcp object`

            Asserting party: the GCP project the organization is bound to.

            - `type: optional "gcp"`

              default: gcp

            - `project_number: string`

          - `Oidc object`

            Asserting party: a customer-registered OIDC federation issuer.

            - `type: optional "oidc"`

              default: oidc

            - `issuer: optional string or null`

              The federation issuer's URL. Null when the presented credential failed verification.

        - `ip_address: optional string or null`

        - `subject: optional string or null`

          The provider's verified identifier for the caller; its form depends on the provider.

        - `user_agent: optional string or null`

      - `AttestedDeviceActor object`

        An attested mobile device authenticated via Apple App Attest.

        - `type: optional "attested_device_actor"`

          default: attested_device_actor

        - `external_client_id: string`

        - `kid_hash: string`

        - `ip_address: optional string or null`

        - `user_agent: optional string or null`

    - `id: optional string`

      Unique identifier for the activity e.g. 'activity_abcd1234'

    - `added_scim_group_ids: optional array of string`

      Directory groups this change added to the member's scope.

    - `added_scope_attribute: optional string or null`

      Directory attribute ("department" / "cost_center") of the added values below. Unset when no attribute value was added.

    - `added_scope_attribute_values: optional array of string`

      The values of that attribute this change added, as the directory carries them (customer directory text).

    - `created_at: optional string`

      When this activity occurred.

      format: date-time

    - `organization_id: optional string or null`

      Organization ID this activity is associated with

    - `organization_uuid: optional string or null`

      Organization UUID where the activity occurred. Null when the activity is not tied to an organization (for example, login and logout events or calls to the Compliance API).

    - `removed_scim_group_ids: optional array of string`

      Directory groups this change removed from the member's scope.

    - `removed_scope_attribute: optional string or null`

      Directory attribute of the removed values below. Unset when no attribute value was removed.

    - `removed_scope_attribute_values: optional array of string`

      The values of that attribute this change removed.

  - `ClaudePluginArchiveAccessed object`

    A version archive of a member-owned plugin, containing that member's own files, was downloaded.

    - `type: optional "claude_plugin_archive_accessed"`

      default: claude_plugin_archive_accessed

    - `actor: APIActor or UserActor or UnauthenticatedUserActor or 9 more`

      - `APIActor object`

        - `type: optional "api_actor"`

          default: api_actor

        - `api_key_id: string`

        - `ip_address: string`

        - `user_agent: string`

      - `UserActor object`

        - `type: optional "user_actor"`

          default: user_actor

        - `email_address: string`

          format: email

        - `ip_address: string`

        - `user_agent: string`

        - `user_id: string`

      - `UnauthenticatedUserActor object`

        - `type: optional "unauthenticated_user_actor"`

          default: unauthenticated_user_actor

        - `ip_address: string`

        - `user_agent: string`

        - `unauthenticated_email_address: optional string or null`

          format: email

      - `AnthropicActor object`

        - `type: optional "anthropic_actor"`

          default: anthropic_actor

        - `email_address: optional string or null`

          format: email

      - `SystemActor object`

        Automated background processing performed by Anthropic systems, acting
        without a user or customer credential.

        - `type: optional "system_actor"`

          default: system_actor

        - `service: optional string or null`

          Name of the automated process that performed the action, when known.

      - `AgentActor object`

        An agent acting under its own identity rather than a user's.

        - `type: optional "agent_actor"`

          default: agent_actor

        - `agent_id: string`

          The agent's ID, such as "cagt_01HX...".

      - `AdminAPIKeyActor object`

        - `type: optional "admin_api_key_actor"`

          default: admin_api_key_actor

        - `admin_api_key_id: string`

        - `ip_address: string`

        - `user_agent: string`

      - `ServiceAccountActor object`

        - `type: optional "service_account_actor"`

          default: service_account_actor

        - `ip_address: string`

        - `service_account_id: string`

        - `user_agent: string`

      - `ScimDirectorySyncActor object`

        - `type: optional "scim_directory_sync_actor"`

          default: scim_directory_sync_actor

        - `directory_id: string`

        - `workos_event_id: string`

        - `idp_connection_type: optional string or null`

      - `FederatedIdentityActor object`

        A federated external workload authenticated via a verified OIDC token.

        Carries the verified issuer, subject, and audience claims from the
        presented JWT.

        - `type: optional "federated_identity_actor"`

          default: federated_identity_actor

        - `issuer: string`

        - `subject: string`

        - `audience: optional array of string`

        - `ip_address: optional string or null`

        - `user_agent: optional string or null`

      - `FederatedActor object`

        An external identity asserted by a trusted provider — a cloud-provider
        gateway or a customer-registered federation issuer — acting without an
        Anthropic-provisioned account or service account.

        - `type: optional "federated_actor"`

          default: federated_actor

        - `provider: Aws or Azure or Gcp or Oidc`

          - `Aws object`

            Asserting party: the AWS account the organization is bound to.

            - `type: optional "aws"`

              default: aws

            - `account_id: string`

            - `signed_principal: string`

              The AWS-signed ARN of the IAM principal that requested the token.

          - `Azure object`

            Asserting party: the Azure subscription the organization is bound to.

            - `type: optional "azure"`

              default: azure

            - `subscription_id: string`

          - `Gcp object`

            Asserting party: the GCP project the organization is bound to.

            - `type: optional "gcp"`

              default: gcp

            - `project_number: string`

          - `Oidc object`

            Asserting party: a customer-registered OIDC federation issuer.

            - `type: optional "oidc"`

              default: oidc

            - `issuer: optional string or null`

              The federation issuer's URL. Null when the presented credential failed verification.

        - `ip_address: optional string or null`

        - `subject: optional string or null`

          The provider's verified identifier for the caller; its form depends on the provider.

        - `user_agent: optional string or null`

      - `AttestedDeviceActor object`

        An attested mobile device authenticated via Apple App Attest.

        - `type: optional "attested_device_actor"`

          default: attested_device_actor

        - `external_client_id: string`

        - `kid_hash: string`

        - `ip_address: optional string or null`

        - `user_agent: optional string or null`

    - `marketplace_id: string`

      The member's personal marketplace the plugin belongs to.

    - `owner_user_id: string`

      The member who owns the plugin.

    - `plugin_id: string`

      The plugin whose archive was downloaded.

    - `plugin_version_id: string`

      The version whose archive was downloaded.

    - `id: optional string`

      Unique identifier for the activity e.g. 'activity_abcd1234'

    - `created_at: optional string`

      When this activity occurred.

      format: date-time

    - `organization_id: optional string or null`

      Organization ID this activity is associated with

    - `organization_uuid: optional string or null`

      Organization UUID where the activity occurred. Null when the activity is not tied to an organization (for example, login and logout events or calls to the Compliance API).

  - `ClaudePluginDownloaded object`

    The archive of the plugin version a member was served was downloaded to install or update the plugin in one of the member's Claude apps (Claude in the browser, the Claude desktop app, Claude Code, or a cloud session). Recorded when the member explicitly installs, updates or downloads the plugin (user_action), and when a fetch creates the member's install record for the plugin — its first delivery to them, whether a background sync of a plugin distributed to them or their own first install, which then carries both records (first_delivery). A plugin the member enabled in Claude is on the feed as claude_plugin_enabled and its later delivery by a client's background sync is not recorded again; nor are re-syncs, or fetches that only display the plugin's files in the browser.

    - `type: optional "claude_plugin_downloaded"`

      default: claude_plugin_downloaded

    - `actor: APIActor or UserActor or UnauthenticatedUserActor or 9 more`

      - `APIActor object`

        - `type: optional "api_actor"`

          default: api_actor

        - `api_key_id: string`

        - `ip_address: string`

        - `user_agent: string`

      - `UserActor object`

        - `type: optional "user_actor"`

          default: user_actor

        - `email_address: string`

          format: email

        - `ip_address: string`

        - `user_agent: string`

        - `user_id: string`

      - `UnauthenticatedUserActor object`

        - `type: optional "unauthenticated_user_actor"`

          default: unauthenticated_user_actor

        - `ip_address: string`

        - `user_agent: string`

        - `unauthenticated_email_address: optional string or null`

          format: email

      - `AnthropicActor object`

        - `type: optional "anthropic_actor"`

          default: anthropic_actor

        - `email_address: optional string or null`

          format: email

      - `SystemActor object`

        Automated background processing performed by Anthropic systems, acting
        without a user or customer credential.

        - `type: optional "system_actor"`

          default: system_actor

        - `service: optional string or null`

          Name of the automated process that performed the action, when known.

      - `AgentActor object`

        An agent acting under its own identity rather than a user's.

        - `type: optional "agent_actor"`

          default: agent_actor

        - `agent_id: string`

          The agent's ID, such as "cagt_01HX...".

      - `AdminAPIKeyActor object`

        - `type: optional "admin_api_key_actor"`

          default: admin_api_key_actor

        - `admin_api_key_id: string`

        - `ip_address: string`

        - `user_agent: string`

      - `ServiceAccountActor object`

        - `type: optional "service_account_actor"`

          default: service_account_actor

        - `ip_address: string`

        - `service_account_id: string`

        - `user_agent: string`

      - `ScimDirectorySyncActor object`

        - `type: optional "scim_directory_sync_actor"`

          default: scim_directory_sync_actor

        - `directory_id: string`

        - `workos_event_id: string`

        - `idp_connection_type: optional string or null`

      - `FederatedIdentityActor object`

        A federated external workload authenticated via a verified OIDC token.

        Carries the verified issuer, subject, and audience claims from the
        presented JWT.

        - `type: optional "federated_identity_actor"`

          default: federated_identity_actor

        - `issuer: string`

        - `subject: string`

        - `audience: optional array of string`

        - `ip_address: optional string or null`

        - `user_agent: optional string or null`

      - `FederatedActor object`

        An external identity asserted by a trusted provider — a cloud-provider
        gateway or a customer-registered federation issuer — acting without an
        Anthropic-provisioned account or service account.

        - `type: optional "federated_actor"`

          default: federated_actor

        - `provider: Aws or Azure or Gcp or Oidc`

          - `Aws object`

            Asserting party: the AWS account the organization is bound to.

            - `type: optional "aws"`

              default: aws

            - `account_id: string`

            - `signed_principal: string`

              The AWS-signed ARN of the IAM principal that requested the token.

          - `Azure object`

            Asserting party: the Azure subscription the organization is bound to.

            - `type: optional "azure"`

              default: azure

            - `subscription_id: string`

          - `Gcp object`

            Asserting party: the GCP project the organization is bound to.

            - `type: optional "gcp"`

              default: gcp

            - `project_number: string`

          - `Oidc object`

            Asserting party: a customer-registered OIDC federation issuer.

            - `type: optional "oidc"`

              default: oidc

            - `issuer: optional string or null`

              The federation issuer's URL. Null when the presented credential failed verification.

        - `ip_address: optional string or null`

        - `subject: optional string or null`

          The provider's verified identifier for the caller; its form depends on the provider.

        - `user_agent: optional string or null`

      - `AttestedDeviceActor object`

        An attested mobile device authenticated via Apple App Attest.

        - `type: optional "attested_device_actor"`

          default: attested_device_actor

        - `external_client_id: string`

        - `kid_hash: string`

        - `ip_address: optional string or null`

        - `user_agent: optional string or null`

    - `marketplace_id: string`

      The marketplace the plugin belongs to.

    - `plugin_id: string`

      The plugin that was downloaded.

    - `id: optional string`

      Unique identifier for the activity e.g. 'activity_abcd1234'

    - `created_at: optional string`

      When this activity occurred.

      format: date-time

    - `organization_id: optional string or null`

      Organization ID this activity is associated with

    - `organization_uuid: optional string or null`

      Organization UUID where the activity occurred. Null when the activity is not tied to an organization (for example, login and logout events or calls to the Compliance API).

    - `plugin_version_id: optional string or null`

      The version whose archive was downloaded; unset for a plugin that predates version records.

    - `reason: optional "first_delivery" or "unspecified" or "user_action" or null`

      Why this download was recorded: the member's explicit action, or the archive's first delivery to them.

      - `"first_delivery"`

      - `"unspecified"`

      - `"user_action"`

  - `ClaudePluginListedWebRequestSitesAccepted object`

    The new sites in a plugin version were accepted for the organization by an admin, so Claude can reach them.

    - `type: optional "claude_plugin_listed_web_request_sites_accepted"`

      default: claude_plugin_listed_web_request_sites_accepted

    - `actor: APIActor or UserActor or UnauthenticatedUserActor or 9 more`

      - `APIActor object`

        - `type: optional "api_actor"`

          default: api_actor

        - `api_key_id: string`

        - `ip_address: string`

        - `user_agent: string`

      - `UserActor object`

        - `type: optional "user_actor"`

          default: user_actor

        - `email_address: string`

          format: email

        - `ip_address: string`

        - `user_agent: string`

        - `user_id: string`

      - `UnauthenticatedUserActor object`

        - `type: optional "unauthenticated_user_actor"`

          default: unauthenticated_user_actor

        - `ip_address: string`

        - `user_agent: string`

        - `unauthenticated_email_address: optional string or null`

          format: email

      - `AnthropicActor object`

        - `type: optional "anthropic_actor"`

          default: anthropic_actor

        - `email_address: optional string or null`

          format: email

      - `SystemActor object`

        Automated background processing performed by Anthropic systems, acting
        without a user or customer credential.

        - `type: optional "system_actor"`

          default: system_actor

        - `service: optional string or null`

          Name of the automated process that performed the action, when known.

      - `AgentActor object`

        An agent acting under its own identity rather than a user's.

        - `type: optional "agent_actor"`

          default: agent_actor

        - `agent_id: string`

          The agent's ID, such as "cagt_01HX...".

      - `AdminAPIKeyActor object`

        - `type: optional "admin_api_key_actor"`

          default: admin_api_key_actor

        - `admin_api_key_id: string`

        - `ip_address: string`

        - `user_agent: string`

      - `ServiceAccountActor object`

        - `type: optional "service_account_actor"`

          default: service_account_actor

        - `ip_address: string`

        - `service_account_id: string`

        - `user_agent: string`

      - `ScimDirectorySyncActor object`

        - `type: optional "scim_directory_sync_actor"`

          default: scim_directory_sync_actor

        - `directory_id: string`

        - `workos_event_id: string`

        - `idp_connection_type: optional string or null`

      - `FederatedIdentityActor object`

        A federated external workload authenticated via a verified OIDC token.

        Carries the verified issuer, subject, and audience claims from the
        presented JWT.

        - `type: optional "federated_identity_actor"`

          default: federated_identity_actor

        - `issuer: string`

        - `subject: string`

        - `audience: optional array of string`

        - `ip_address: optional string or null`

        - `user_agent: optional string or null`

      - `FederatedActor object`

        An external identity asserted by a trusted provider — a cloud-provider
        gateway or a customer-registered federation issuer — acting without an
        Anthropic-provisioned account or service account.

        - `type: optional "federated_actor"`

          default: federated_actor

        - `provider: Aws or Azure or Gcp or Oidc`

          - `Aws object`

            Asserting party: the AWS account the organization is bound to.

            - `type: optional "aws"`

              default: aws

            - `account_id: string`

            - `signed_principal: string`

              The AWS-signed ARN of the IAM principal that requested the token.

          - `Azure object`

            Asserting party: the Azure subscription the organization is bound to.

            - `type: optional "azure"`

              default: azure

            - `subscription_id: string`

          - `Gcp object`

            Asserting party: the GCP project the organization is bound to.

            - `type: optional "gcp"`

              default: gcp

            - `project_number: string`

          - `Oidc object`

            Asserting party: a customer-registered OIDC federation issuer.

            - `type: optional "oidc"`

              default: oidc

            - `issuer: optional string or null`

              The federation issuer's URL. Null when the presented credential failed verification.

        - `ip_address: optional string or null`

        - `subject: optional string or null`

          The provider's verified identifier for the caller; its form depends on the provider.

        - `user_agent: optional string or null`

      - `AttestedDeviceActor object`

        An attested mobile device authenticated via Apple App Attest.

        - `type: optional "attested_device_actor"`

          default: attested_device_actor

        - `external_client_id: string`

        - `kid_hash: string`

        - `ip_address: optional string or null`

        - `user_agent: optional string or null`

    - `marketplace_id: string`

      The marketplace the plugin belongs to.

    - `opened_site_count: number`

      How many sites this change opened for the organization.

    - `plugin_id: string`

      The plugin whose new sites were accepted.

    - `plugin_version_id: string`

      The version whose sites were accepted.

    - `id: optional string`

      Unique identifier for the activity e.g. 'activity_abcd1234'

    - `created_at: optional string`

      When this activity occurred.

      format: date-time

    - `organization_id: optional string or null`

      Organization ID this activity is associated with

    - `organization_uuid: optional string or null`

      Organization UUID where the activity occurred. Null when the activity is not tied to an organization (for example, login and logout events or calls to the Compliance API).

    - `previous_plugin_version_id: optional string or null`

      The version whose sites the organization had accepted before this change. Unset when there was none.

  - `ClaudePluginSecurityScanOverrideUpdated object`

    An administrator allowed a plugin version despite its security scan's verdict, or that allowance was revoked.

    - `type: optional "claude_plugin_security_scan_override_updated"`

      default: claude_plugin_security_scan_override_updated

    - `action: "allowed" or "revoked" or "unspecified"`

      Whether the allowance was recorded or revoked.

      - `"allowed"`

      - `"revoked"`

      - `"unspecified"`

    - `actor: APIActor or UserActor or UnauthenticatedUserActor or 9 more`

      - `APIActor object`

        - `type: optional "api_actor"`

          default: api_actor

        - `api_key_id: string`

        - `ip_address: string`

        - `user_agent: string`

      - `UserActor object`

        - `type: optional "user_actor"`

          default: user_actor

        - `email_address: string`

          format: email

        - `ip_address: string`

        - `user_agent: string`

        - `user_id: string`

      - `UnauthenticatedUserActor object`

        - `type: optional "unauthenticated_user_actor"`

          default: unauthenticated_user_actor

        - `ip_address: string`

        - `user_agent: string`

        - `unauthenticated_email_address: optional string or null`

          format: email

      - `AnthropicActor object`

        - `type: optional "anthropic_actor"`

          default: anthropic_actor

        - `email_address: optional string or null`

          format: email

      - `SystemActor object`

        Automated background processing performed by Anthropic systems, acting
        without a user or customer credential.

        - `type: optional "system_actor"`

          default: system_actor

        - `service: optional string or null`

          Name of the automated process that performed the action, when known.

      - `AgentActor object`

        An agent acting under its own identity rather than a user's.

        - `type: optional "agent_actor"`

          default: agent_actor

        - `agent_id: string`

          The agent's ID, such as "cagt_01HX...".

      - `AdminAPIKeyActor object`

        - `type: optional "admin_api_key_actor"`

          default: admin_api_key_actor

        - `admin_api_key_id: string`

        - `ip_address: string`

        - `user_agent: string`

      - `ServiceAccountActor object`

        - `type: optional "service_account_actor"`

          default: service_account_actor

        - `ip_address: string`

        - `service_account_id: string`

        - `user_agent: string`

      - `ScimDirectorySyncActor object`

        - `type: optional "scim_directory_sync_actor"`

          default: scim_directory_sync_actor

        - `directory_id: string`

        - `workos_event_id: string`

        - `idp_connection_type: optional string or null`

      - `FederatedIdentityActor object`

        A federated external workload authenticated via a verified OIDC token.

        Carries the verified issuer, subject, and audience claims from the
        presented JWT.

        - `type: optional "federated_identity_actor"`

          default: federated_identity_actor

        - `issuer: string`

        - `subject: string`

        - `audience: optional array of string`

        - `ip_address: optional string or null`

        - `user_agent: optional string or null`

      - `FederatedActor object`

        An external identity asserted by a trusted provider — a cloud-provider
        gateway or a customer-registered federation issuer — acting without an
        Anthropic-provisioned account or service account.

        - `type: optional "federated_actor"`

          default: federated_actor

        - `provider: Aws or Azure or Gcp or Oidc`

          - `Aws object`

            Asserting party: the AWS account the organization is bound to.

            - `type: optional "aws"`

              default: aws

            - `account_id: string`

            - `signed_principal: string`

              The AWS-signed ARN of the IAM principal that requested the token.

          - `Azure object`

            Asserting party: the Azure subscription the organization is bound to.

            - `type: optional "azure"`

              default: azure

            - `subscription_id: string`

          - `Gcp object`

            Asserting party: the GCP project the organization is bound to.

            - `type: optional "gcp"`

              default: gcp

            - `project_number: string`

          - `Oidc object`

            Asserting party: a customer-registered OIDC federation issuer.

            - `type: optional "oidc"`

              default: oidc

            - `issuer: optional string or null`

              The federation issuer's URL. Null when the presented credential failed verification.

        - `ip_address: optional string or null`

        - `subject: optional string or null`

          The provider's verified identifier for the caller; its form depends on the provider.

        - `user_agent: optional string or null`

      - `AttestedDeviceActor object`

        An attested mobile device authenticated via Apple App Attest.

        - `type: optional "attested_device_actor"`

          default: attested_device_actor

        - `external_client_id: string`

        - `kid_hash: string`

        - `ip_address: optional string or null`

        - `user_agent: optional string or null`

    - `marketplace_id: string`

      The marketplace the plugin belongs to.

    - `plugin_id: string`

      Identifier of the plugin.

    - `plugin_version: string`

      Version of the plugin the decision applies to, as the security scan reported it.

    - `plugin_version_id: string`

      Identifier of the plugin version the decision applies to.

    - `revocation_reason: "admin" or "superseded" or "unspecified"`

      Why the allowance was revoked: admin when an administrator revoked it; superseded when the system revoked it because a newer completed scan replaced the allowed one or the allowed scan was no longer on record; unspecified when the allowance was recorded. The system records a superseded revocation only when an administrator next allows or revokes on the version, so the event can come long after the allowance stopped applying, or not at all.

      - `"admin"`

      - `"superseded"`

      - `"unspecified"`

    - `scan_id: string`

      Identifier of the security scan whose verdict the decision applies to.

    - `id: optional string`

      Unique identifier for the activity e.g. 'activity_abcd1234'

    - `allowed_at: optional string or null`

      When the allowance was recorded (on a revocation, when the revoked allowance had been recorded).

      format: date-time

    - `allowed_by_user_id: optional string or null`

      On a revocation, the administrator who had recorded the allowance; null on an allow, where the event's actor is the administrator who allowed it.

    - `created_at: optional string`

      When this activity occurred.

      format: date-time

    - `organization_id: optional string or null`

      Organization ID this activity is associated with

    - `organization_uuid: optional string or null`

      Organization UUID where the activity occurred. Null when the activity is not tied to an organization (for example, login and logout events or calls to the Compliance API).

    - `scan: optional object or null`

      A snapshot of the security scan in effect for the version at that moment; null when the version had no scan or the scan's result could not be read.

      - `assessment: "fail" or "pass" or "unknown" or 2 more`

        The Anthropic security scan's own verdict.

        - `"fail"`

        - `"pass"`

        - `"unknown"`

        - `"unspecified"`

        - `"warn"`

      - `combined_assessment: "fail" or "pass" or "unknown" or 2 more`

        The scan's overall verdict; never less strict than assessment. From least to most strict: pass, warn, unknown, fail.

        - `"fail"`

        - `"pass"`

        - `"unknown"`

        - `"unspecified"`

        - `"warn"`

      - `scan_id: string`

        Identifier of the scan described here. It differs from the event's scan_id when a newer completed scan had replaced the allowed one, or the allowed scan was no longer on record.

      - `content_hash: optional string or null`

        A fingerprint of the scanned files: scans with the same value scanned the same content. Null when the scan had not completed, or was recorded before fingerprints were kept.

      - `reason: optional string or null`

        The main reason code behind the scan's own warn or fail verdict, for example "covert-record-tampering".

      - `secondary_reasons: optional array of string`

        Further reason codes the scan reported.

  - `ClaudePluginServedVersionUpdated object`

    A plugin's served version was updated: an administrator or the owner chose a version, a saved or synchronized version became the served version, or an accepted library submission was published into the plugin.

    - `type: optional "claude_plugin_served_version_updated"`

      default: claude_plugin_served_version_updated

    - `actor: APIActor or UserActor or UnauthenticatedUserActor or 9 more`

      - `APIActor object`

        - `type: optional "api_actor"`

          default: api_actor

        - `api_key_id: string`

        - `ip_address: string`

        - `user_agent: string`

      - `UserActor object`

        - `type: optional "user_actor"`

          default: user_actor

        - `email_address: string`

          format: email

        - `ip_address: string`

        - `user_agent: string`

        - `user_id: string`

      - `UnauthenticatedUserActor object`

        - `type: optional "unauthenticated_user_actor"`

          default: unauthenticated_user_actor

        - `ip_address: string`

        - `user_agent: string`

        - `unauthenticated_email_address: optional string or null`

          format: email

      - `AnthropicActor object`

        - `type: optional "anthropic_actor"`

          default: anthropic_actor

        - `email_address: optional string or null`

          format: email

      - `SystemActor object`

        Automated background processing performed by Anthropic systems, acting
        without a user or customer credential.

        - `type: optional "system_actor"`

          default: system_actor

        - `service: optional string or null`

          Name of the automated process that performed the action, when known.

      - `AgentActor object`

        An agent acting under its own identity rather than a user's.

        - `type: optional "agent_actor"`

          default: agent_actor

        - `agent_id: string`

          The agent's ID, such as "cagt_01HX...".

      - `AdminAPIKeyActor object`

        - `type: optional "admin_api_key_actor"`

          default: admin_api_key_actor

        - `admin_api_key_id: string`

        - `ip_address: string`

        - `user_agent: string`

      - `ServiceAccountActor object`

        - `type: optional "service_account_actor"`

          default: service_account_actor

        - `ip_address: string`

        - `service_account_id: string`

        - `user_agent: string`

      - `ScimDirectorySyncActor object`

        - `type: optional "scim_directory_sync_actor"`

          default: scim_directory_sync_actor

        - `directory_id: string`

        - `workos_event_id: string`

        - `idp_connection_type: optional string or null`

      - `FederatedIdentityActor object`

        A federated external workload authenticated via a verified OIDC token.

        Carries the verified issuer, subject, and audience claims from the
        presented JWT.

        - `type: optional "federated_identity_actor"`

          default: federated_identity_actor

        - `issuer: string`

        - `subject: string`

        - `audience: optional array of string`

        - `ip_address: optional string or null`

        - `user_agent: optional string or null`

      - `FederatedActor object`

        An external identity asserted by a trusted provider — a cloud-provider
        gateway or a customer-registered federation issuer — acting without an
        Anthropic-provisioned account or service account.

        - `type: optional "federated_actor"`

          default: federated_actor

        - `provider: Aws or Azure or Gcp or Oidc`

          - `Aws object`

            Asserting party: the AWS account the organization is bound to.

            - `type: optional "aws"`

              default: aws

            - `account_id: string`

            - `signed_principal: string`

              The AWS-signed ARN of the IAM principal that requested the token.

          - `Azure object`

            Asserting party: the Azure subscription the organization is bound to.

            - `type: optional "azure"`

              default: azure

            - `subscription_id: string`

          - `Gcp object`

            Asserting party: the GCP project the organization is bound to.

            - `type: optional "gcp"`

              default: gcp

            - `project_number: string`

          - `Oidc object`

            Asserting party: a customer-registered OIDC federation issuer.

            - `type: optional "oidc"`

              default: oidc

            - `issuer: optional string or null`

              The federation issuer's URL. Null when the presented credential failed verification.

        - `ip_address: optional string or null`

        - `subject: optional string or null`

          The provider's verified identifier for the caller; its form depends on the provider.

        - `user_agent: optional string or null`

      - `AttestedDeviceActor object`

        An attested mobile device authenticated via Apple App Attest.

        - `type: optional "attested_device_actor"`

          default: attested_device_actor

        - `external_client_id: string`

        - `kid_hash: string`

        - `ip_address: optional string or null`

        - `user_agent: optional string or null`

    - `marketplace_id: string`

      The marketplace the plugin belongs to.

    - `plugin_id: string`

      The plugin whose served version was updated.

    - `to_plugin_version_id: string`

      The served version after the update.

    - `trigger: "library_publish" or "manual" or "marketplace_sync" or 2 more`

      What caused the update.

      - `"library_publish"`

      - `"manual"`

      - `"marketplace_sync"`

      - `"save"`

      - `"unspecified"`

    - `id: optional string`

      Unique identifier for the activity e.g. 'activity_abcd1234'

    - `created_at: optional string`

      When this activity occurred.

      format: date-time

    - `from_plugin_version_id: optional string or null`

      The served version before the update; the same as to_plugin_version_id when the update kept the served version. Unset when the plugin had no served version.

    - `organization_id: optional string or null`

      Organization ID this activity is associated with

    - `organization_uuid: optional string or null`

      Organization UUID where the activity occurred. Null when the activity is not tied to an organization (for example, login and logout events or calls to the Compliance API).

  - `ClaudePluginVersionCreated object`

    A new version of a plugin was created.

    - `type: optional "claude_plugin_version_created"`

      default: claude_plugin_version_created

    - `actor: APIActor or UserActor or UnauthenticatedUserActor or 9 more`

      - `APIActor object`

        - `type: optional "api_actor"`

          default: api_actor

        - `api_key_id: string`

        - `ip_address: string`

        - `user_agent: string`

      - `UserActor object`

        - `type: optional "user_actor"`

          default: user_actor

        - `email_address: string`

          format: email

        - `ip_address: string`

        - `user_agent: string`

        - `user_id: string`

      - `UnauthenticatedUserActor object`

        - `type: optional "unauthenticated_user_actor"`

          default: unauthenticated_user_actor

        - `ip_address: string`

        - `user_agent: string`

        - `unauthenticated_email_address: optional string or null`

          format: email

      - `AnthropicActor object`

        - `type: optional "anthropic_actor"`

          default: anthropic_actor

        - `email_address: optional string or null`

          format: email

      - `SystemActor object`

        Automated background processing performed by Anthropic systems, acting
        without a user or customer credential.

        - `type: optional "system_actor"`

          default: system_actor

        - `service: optional string or null`

          Name of the automated process that performed the action, when known.

      - `AgentActor object`

        An agent acting under its own identity rather than a user's.

        - `type: optional "agent_actor"`

          default: agent_actor

        - `agent_id: string`

          The agent's ID, such as "cagt_01HX...".

      - `AdminAPIKeyActor object`

        - `type: optional "admin_api_key_actor"`

          default: admin_api_key_actor

        - `admin_api_key_id: string`

        - `ip_address: string`

        - `user_agent: string`

      - `ServiceAccountActor object`

        - `type: optional "service_account_actor"`

          default: service_account_actor

        - `ip_address: string`

        - `service_account_id: string`

        - `user_agent: string`

      - `ScimDirectorySyncActor object`

        - `type: optional "scim_directory_sync_actor"`

          default: scim_directory_sync_actor

        - `directory_id: string`

        - `workos_event_id: string`

        - `idp_connection_type: optional string or null`

      - `FederatedIdentityActor object`

        A federated external workload authenticated via a verified OIDC token.

        Carries the verified issuer, subject, and audience claims from the
        presented JWT.

        - `type: optional "federated_identity_actor"`

          default: federated_identity_actor

        - `issuer: string`

        - `subject: string`

        - `audience: optional array of string`

        - `ip_address: optional string or null`

        - `user_agent: optional string or null`

      - `FederatedActor object`

        An external identity asserted by a trusted provider — a cloud-provider
        gateway or a customer-registered federation issuer — acting without an
        Anthropic-provisioned account or service account.

        - `type: optional "federated_actor"`

          default: federated_actor

        - `provider: Aws or Azure or Gcp or Oidc`

          - `Aws object`

            Asserting party: the AWS account the organization is bound to.

            - `type: optional "aws"`

              default: aws

            - `account_id: string`

            - `signed_principal: string`

              The AWS-signed ARN of the IAM principal that requested the token.

          - `Azure object`

            Asserting party: the Azure subscription the organization is bound to.

            - `type: optional "azure"`

              default: azure

            - `subscription_id: string`

          - `Gcp object`

            Asserting party: the GCP project the organization is bound to.

            - `type: optional "gcp"`

              default: gcp

            - `project_number: string`

          - `Oidc object`

            Asserting party: a customer-registered OIDC federation issuer.

            - `type: optional "oidc"`

              default: oidc

            - `issuer: optional string or null`

              The federation issuer's URL. Null when the presented credential failed verification.

        - `ip_address: optional string or null`

        - `subject: optional string or null`

          The provider's verified identifier for the caller; its form depends on the provider.

        - `user_agent: optional string or null`

      - `AttestedDeviceActor object`

        An attested mobile device authenticated via Apple App Attest.

        - `type: optional "attested_device_actor"`

          default: attested_device_actor

        - `external_client_id: string`

        - `kid_hash: string`

        - `ip_address: optional string or null`

        - `user_agent: optional string or null`

    - `is_initial_version: boolean`

      Whether this version also created the plugin (its first version).

    - `marketplace_id: string`

      The marketplace the plugin belongs to.

    - `origin: "library_publish" or "marketplace_sync" or "unspecified" or "upload"`

      How the version came to exist.

      - `"library_publish"`

      - `"marketplace_sync"`

      - `"unspecified"`

      - `"upload"`

    - `plugin_id: string`

      The plugin that gained a version.

    - `plugin_version_id: string`

      The new version.

    - `id: optional string`

      Unique identifier for the activity e.g. 'activity_abcd1234'

    - `became_served_version: optional boolean or null`

      Whether this became the plugin's served version as soon as it was created; if so, there may be no claude_plugin_served_version_updated record for the change. When false, the served version stayed as it was, and making this the served version later is recorded as claude_plugin_served_version_updated.

    - `created_at: optional string`

      When this activity occurred.

      format: date-time

    - `organization_id: optional string or null`

      Organization ID this activity is associated with

    - `organization_uuid: optional string or null`

      Organization UUID where the activity occurred. Null when the activity is not tied to an organization (for example, login and logout events or calls to the Compliance API).

  - `ClaudeProjectSyncSourceCreated object`

    A sync source was connected to a Claude project's knowledge base.

    - `type: optional "claude_project_sync_source_created"`

      default: claude_project_sync_source_created

    - `actor: APIActor or UserActor or UnauthenticatedUserActor or 9 more`

      - `APIActor object`

        - `type: optional "api_actor"`

          default: api_actor

        - `api_key_id: string`

        - `ip_address: string`

        - `user_agent: string`

      - `UserActor object`

        - `type: optional "user_actor"`

          default: user_actor

        - `email_address: string`

          format: email

        - `ip_address: string`

        - `user_agent: string`

        - `user_id: string`

      - `UnauthenticatedUserActor object`

        - `type: optional "unauthenticated_user_actor"`

          default: unauthenticated_user_actor

        - `ip_address: string`

        - `user_agent: string`

        - `unauthenticated_email_address: optional string or null`

          format: email

      - `AnthropicActor object`

        - `type: optional "anthropic_actor"`

          default: anthropic_actor

        - `email_address: optional string or null`

          format: email

      - `SystemActor object`

        Automated background processing performed by Anthropic systems, acting
        without a user or customer credential.

        - `type: optional "system_actor"`

          default: system_actor

        - `service: optional string or null`

          Name of the automated process that performed the action, when known.

      - `AgentActor object`

        An agent acting under its own identity rather than a user's.

        - `type: optional "agent_actor"`

          default: agent_actor

        - `agent_id: string`

          The agent's ID, such as "cagt_01HX...".

      - `AdminAPIKeyActor object`

        - `type: optional "admin_api_key_actor"`

          default: admin_api_key_actor

        - `admin_api_key_id: string`

        - `ip_address: string`

        - `user_agent: string`

      - `ServiceAccountActor object`

        - `type: optional "service_account_actor"`

          default: service_account_actor

        - `ip_address: string`

        - `service_account_id: string`

        - `user_agent: string`

      - `ScimDirectorySyncActor object`

        - `type: optional "scim_directory_sync_actor"`

          default: scim_directory_sync_actor

        - `directory_id: string`

        - `workos_event_id: string`

        - `idp_connection_type: optional string or null`

      - `FederatedIdentityActor object`

        A federated external workload authenticated via a verified OIDC token.

        Carries the verified issuer, subject, and audience claims from the
        presented JWT.

        - `type: optional "federated_identity_actor"`

          default: federated_identity_actor

        - `issuer: string`

        - `subject: string`

        - `audience: optional array of string`

        - `ip_address: optional string or null`

        - `user_agent: optional string or null`

      - `FederatedActor object`

        An external identity asserted by a trusted provider — a cloud-provider
        gateway or a customer-registered federation issuer — acting without an
        Anthropic-provisioned account or service account.

        - `type: optional "federated_actor"`

          default: federated_actor

        - `provider: Aws or Azure or Gcp or Oidc`

          - `Aws object`

            Asserting party: the AWS account the organization is bound to.

            - `type: optional "aws"`

              default: aws

            - `account_id: string`

            - `signed_principal: string`

              The AWS-signed ARN of the IAM principal that requested the token.

          - `Azure object`

            Asserting party: the Azure subscription the organization is bound to.

            - `type: optional "azure"`

              default: azure

            - `subscription_id: string`

          - `Gcp object`

            Asserting party: the GCP project the organization is bound to.

            - `type: optional "gcp"`

              default: gcp

            - `project_number: string`

          - `Oidc object`

            Asserting party: a customer-registered OIDC federation issuer.

            - `type: optional "oidc"`

              default: oidc

            - `issuer: optional string or null`

              The federation issuer's URL. Null when the presented credential failed verification.

        - `ip_address: optional string or null`

        - `subject: optional string or null`

          The provider's verified identifier for the caller; its form depends on the provider.

        - `user_agent: optional string or null`

      - `AttestedDeviceActor object`

        An attested mobile device authenticated via Apple App Attest.

        - `type: optional "attested_device_actor"`

          default: attested_device_actor

        - `external_client_id: string`

        - `kid_hash: string`

        - `ip_address: optional string or null`

        - `user_agent: optional string or null`

    - `claude_project_id: string`

      Tagged ID of the project the sync source was connected to.

    - `claude_project_sync_source_id: string`

      Tagged ID of the per-project sync source that was created.

    - `provider: string`

      The external provider backing the sync source, e.g. `github`, `google_drive`, `outline`, `slack`, `salesforce`, `google_calendar`, `gmail`, `asana`, or `mcp_resources`.

    - `id: optional string`

      Unique identifier for the activity e.g. 'activity_abcd1234'

    - `created_at: optional string`

      When this activity occurred.

      format: date-time

    - `organization_id: optional string or null`

      Organization ID this activity is associated with

    - `organization_uuid: optional string or null`

      Organization UUID where the activity occurred. Null when the activity is not tied to an organization (for example, login and logout events or calls to the Compliance API).

    - `resource_descriptor: optional string or null`

      A short provider-specific identifier for the external resource that was connected, e.g. `owner/repo` for GitHub or a file ID for Google Drive.

  - `ClaudeProjectSyncSourceDeleted object`

    A sync source was disconnected from a Claude project's knowledge base.

    - `type: optional "claude_project_sync_source_deleted"`

      default: claude_project_sync_source_deleted

    - `actor: APIActor or UserActor or UnauthenticatedUserActor or 9 more`

      - `APIActor object`

        - `type: optional "api_actor"`

          default: api_actor

        - `api_key_id: string`

        - `ip_address: string`

        - `user_agent: string`

      - `UserActor object`

        - `type: optional "user_actor"`

          default: user_actor

        - `email_address: string`

          format: email

        - `ip_address: string`

        - `user_agent: string`

        - `user_id: string`

      - `UnauthenticatedUserActor object`

        - `type: optional "unauthenticated_user_actor"`

          default: unauthenticated_user_actor

        - `ip_address: string`

        - `user_agent: string`

        - `unauthenticated_email_address: optional string or null`

          format: email

      - `AnthropicActor object`

        - `type: optional "anthropic_actor"`

          default: anthropic_actor

        - `email_address: optional string or null`

          format: email

      - `SystemActor object`

        Automated background processing performed by Anthropic systems, acting
        without a user or customer credential.

        - `type: optional "system_actor"`

          default: system_actor

        - `service: optional string or null`

          Name of the automated process that performed the action, when known.

      - `AgentActor object`

        An agent acting under its own identity rather than a user's.

        - `type: optional "agent_actor"`

          default: agent_actor

        - `agent_id: string`

          The agent's ID, such as "cagt_01HX...".

      - `AdminAPIKeyActor object`

        - `type: optional "admin_api_key_actor"`

          default: admin_api_key_actor

        - `admin_api_key_id: string`

        - `ip_address: string`

        - `user_agent: string`

      - `ServiceAccountActor object`

        - `type: optional "service_account_actor"`

          default: service_account_actor

        - `ip_address: string`

        - `service_account_id: string`

        - `user_agent: string`

      - `ScimDirectorySyncActor object`

        - `type: optional "scim_directory_sync_actor"`

          default: scim_directory_sync_actor

        - `directory_id: string`

        - `workos_event_id: string`

        - `idp_connection_type: optional string or null`

      - `FederatedIdentityActor object`

        A federated external workload authenticated via a verified OIDC token.

        Carries the verified issuer, subject, and audience claims from the
        presented JWT.

        - `type: optional "federated_identity_actor"`

          default: federated_identity_actor

        - `issuer: string`

        - `subject: string`

        - `audience: optional array of string`

        - `ip_address: optional string or null`

        - `user_agent: optional string or null`

      - `FederatedActor object`

        An external identity asserted by a trusted provider — a cloud-provider
        gateway or a customer-registered federation issuer — acting without an
        Anthropic-provisioned account or service account.

        - `type: optional "federated_actor"`

          default: federated_actor

        - `provider: Aws or Azure or Gcp or Oidc`

          - `Aws object`

            Asserting party: the AWS account the organization is bound to.

            - `type: optional "aws"`

              default: aws

            - `account_id: string`

            - `signed_principal: string`

              The AWS-signed ARN of the IAM principal that requested the token.

          - `Azure object`

            Asserting party: the Azure subscription the organization is bound to.

            - `type: optional "azure"`

              default: azure

            - `subscription_id: string`

          - `Gcp object`

            Asserting party: the GCP project the organization is bound to.

            - `type: optional "gcp"`

              default: gcp

            - `project_number: string`

          - `Oidc object`

            Asserting party: a customer-registered OIDC federation issuer.

            - `type: optional "oidc"`

              default: oidc

            - `issuer: optional string or null`

              The federation issuer's URL. Null when the presented credential failed verification.

        - `ip_address: optional string or null`

        - `subject: optional string or null`

          The provider's verified identifier for the caller; its form depends on the provider.

        - `user_agent: optional string or null`

      - `AttestedDeviceActor object`

        An attested mobile device authenticated via Apple App Attest.

        - `type: optional "attested_device_actor"`

          default: attested_device_actor

        - `external_client_id: string`

        - `kid_hash: string`

        - `ip_address: optional string or null`

        - `user_agent: optional string or null`

    - `claude_project_id: string`

      Tagged ID of the project the sync source was disconnected from.

    - `claude_project_sync_source_id: string`

      Tagged ID of the per-project sync source that was deleted.

    - `provider: string`

      The external provider backing the sync source. Always `unspecified` for deletion events.

    - `id: optional string`

      Unique identifier for the activity e.g. 'activity_abcd1234'

    - `created_at: optional string`

      When this activity occurred.

      format: date-time

    - `organization_id: optional string or null`

      Organization ID this activity is associated with

    - `organization_uuid: optional string or null`

      Organization UUID where the activity occurred. Null when the activity is not tied to an organization (for example, login and logout events or calls to the Compliance API).

  - `ClaudeProjectSyncSourceUpdated object`

    A Claude project sync source's configuration was updated.

    - `type: optional "claude_project_sync_source_updated"`

      default: claude_project_sync_source_updated

    - `actor: APIActor or UserActor or UnauthenticatedUserActor or 9 more`

      - `APIActor object`

        - `type: optional "api_actor"`

          default: api_actor

        - `api_key_id: string`

        - `ip_address: string`

        - `user_agent: string`

      - `UserActor object`

        - `type: optional "user_actor"`

          default: user_actor

        - `email_address: string`

          format: email

        - `ip_address: string`

        - `user_agent: string`

        - `user_id: string`

      - `UnauthenticatedUserActor object`

        - `type: optional "unauthenticated_user_actor"`

          default: unauthenticated_user_actor

        - `ip_address: string`

        - `user_agent: string`

        - `unauthenticated_email_address: optional string or null`

          format: email

      - `AnthropicActor object`

        - `type: optional "anthropic_actor"`

          default: anthropic_actor

        - `email_address: optional string or null`

          format: email

      - `SystemActor object`

        Automated background processing performed by Anthropic systems, acting
        without a user or customer credential.

        - `type: optional "system_actor"`

          default: system_actor

        - `service: optional string or null`

          Name of the automated process that performed the action, when known.

      - `AgentActor object`

        An agent acting under its own identity rather than a user's.

        - `type: optional "agent_actor"`

          default: agent_actor

        - `agent_id: string`

          The agent's ID, such as "cagt_01HX...".

      - `AdminAPIKeyActor object`

        - `type: optional "admin_api_key_actor"`

          default: admin_api_key_actor

        - `admin_api_key_id: string`

        - `ip_address: string`

        - `user_agent: string`

      - `ServiceAccountActor object`

        - `type: optional "service_account_actor"`

          default: service_account_actor

        - `ip_address: string`

        - `service_account_id: string`

        - `user_agent: string`

      - `ScimDirectorySyncActor object`

        - `type: optional "scim_directory_sync_actor"`

          default: scim_directory_sync_actor

        - `directory_id: string`

        - `workos_event_id: string`

        - `idp_connection_type: optional string or null`

      - `FederatedIdentityActor object`

        A federated external workload authenticated via a verified OIDC token.

        Carries the verified issuer, subject, and audience claims from the
        presented JWT.

        - `type: optional "federated_identity_actor"`

          default: federated_identity_actor

        - `issuer: string`

        - `subject: string`

        - `audience: optional array of string`

        - `ip_address: optional string or null`

        - `user_agent: optional string or null`

      - `FederatedActor object`

        An external identity asserted by a trusted provider — a cloud-provider
        gateway or a customer-registered federation issuer — acting without an
        Anthropic-provisioned account or service account.

        - `type: optional "federated_actor"`

          default: federated_actor

        - `provider: Aws or Azure or Gcp or Oidc`

          - `Aws object`

            Asserting party: the AWS account the organization is bound to.

            - `type: optional "aws"`

              default: aws

            - `account_id: string`

            - `signed_principal: string`

              The AWS-signed ARN of the IAM principal that requested the token.

          - `Azure object`

            Asserting party: the Azure subscription the organization is bound to.

            - `type: optional "azure"`

              default: azure

            - `subscription_id: string`

          - `Gcp object`

            Asserting party: the GCP project the organization is bound to.

            - `type: optional "gcp"`

              default: gcp

            - `project_number: string`

          - `Oidc object`

            Asserting party: a customer-registered OIDC federation issuer.

            - `type: optional "oidc"`

              default: oidc

            - `issuer: optional string or null`

              The federation issuer's URL. Null when the presented credential failed verification.

        - `ip_address: optional string or null`

        - `subject: optional string or null`

          The provider's verified identifier for the caller; its form depends on the provider.

        - `user_agent: optional string or null`

      - `AttestedDeviceActor object`

        An attested mobile device authenticated via Apple App Attest.

        - `type: optional "attested_device_actor"`

          default: attested_device_actor

        - `external_client_id: string`

        - `kid_hash: string`

        - `ip_address: optional string or null`

        - `user_agent: optional string or null`

    - `claude_project_id: string`

      Tagged ID of the project the sync source belongs to.

    - `claude_project_sync_source_id: string`

      Tagged ID of the per-project sync source that was updated.

    - `provider: string`

      The external provider backing the sync source, e.g. `github`, `google_drive`, `outline`, `slack`, `salesforce`, `google_calendar`, `gmail`, `asana`, or `mcp_resources`.

    - `id: optional string`

      Unique identifier for the activity e.g. 'activity_abcd1234'

    - `config_changed: optional boolean or null`

      Whether the update changed the stored sync-source configuration, including sync settings such as path filters. False for a re-sync or a metadata-only refresh of the same resource.

    - `created_at: optional string`

      When this activity occurred.

      format: date-time

    - `organization_id: optional string or null`

      Organization ID this activity is associated with

    - `organization_uuid: optional string or null`

      Organization UUID where the activity occurred. Null when the activity is not tied to an organization (for example, login and logout events or calls to the Compliance API).

    - `resource_descriptor: optional string or null`

      A short provider-specific identifier for the external resource after the update, e.g. `owner/repo` for GitHub or a file ID for Google Drive.

  - `ClaudeProjectTagKeyCreated object`

    A tag key for Claude projects, such as a cost code, was created.

    - `type: optional "claude_project_tag_key_created"`

      default: claude_project_tag_key_created

    - `actor: APIActor or UserActor or UnauthenticatedUserActor or 9 more`

      - `APIActor object`

        - `type: optional "api_actor"`

          default: api_actor

        - `api_key_id: string`

        - `ip_address: string`

        - `user_agent: string`

      - `UserActor object`

        - `type: optional "user_actor"`

          default: user_actor

        - `email_address: string`

          format: email

        - `ip_address: string`

        - `user_agent: string`

        - `user_id: string`

      - `UnauthenticatedUserActor object`

        - `type: optional "unauthenticated_user_actor"`

          default: unauthenticated_user_actor

        - `ip_address: string`

        - `user_agent: string`

        - `unauthenticated_email_address: optional string or null`

          format: email

      - `AnthropicActor object`

        - `type: optional "anthropic_actor"`

          default: anthropic_actor

        - `email_address: optional string or null`

          format: email

      - `SystemActor object`

        Automated background processing performed by Anthropic systems, acting
        without a user or customer credential.

        - `type: optional "system_actor"`

          default: system_actor

        - `service: optional string or null`

          Name of the automated process that performed the action, when known.

      - `AgentActor object`

        An agent acting under its own identity rather than a user's.

        - `type: optional "agent_actor"`

          default: agent_actor

        - `agent_id: string`

          The agent's ID, such as "cagt_01HX...".

      - `AdminAPIKeyActor object`

        - `type: optional "admin_api_key_actor"`

          default: admin_api_key_actor

        - `admin_api_key_id: string`

        - `ip_address: string`

        - `user_agent: string`

      - `ServiceAccountActor object`

        - `type: optional "service_account_actor"`

          default: service_account_actor

        - `ip_address: string`

        - `service_account_id: string`

        - `user_agent: string`

      - `ScimDirectorySyncActor object`

        - `type: optional "scim_directory_sync_actor"`

          default: scim_directory_sync_actor

        - `directory_id: string`

        - `workos_event_id: string`

        - `idp_connection_type: optional string or null`

      - `FederatedIdentityActor object`

        A federated external workload authenticated via a verified OIDC token.

        Carries the verified issuer, subject, and audience claims from the
        presented JWT.

        - `type: optional "federated_identity_actor"`

          default: federated_identity_actor

        - `issuer: string`

        - `subject: string`

        - `audience: optional array of string`

        - `ip_address: optional string or null`

        - `user_agent: optional string or null`

      - `FederatedActor object`

        An external identity asserted by a trusted provider — a cloud-provider
        gateway or a customer-registered federation issuer — acting without an
        Anthropic-provisioned account or service account.

        - `type: optional "federated_actor"`

          default: federated_actor

        - `provider: Aws or Azure or Gcp or Oidc`

          - `Aws object`

            Asserting party: the AWS account the organization is bound to.

            - `type: optional "aws"`

              default: aws

            - `account_id: string`

            - `signed_principal: string`

              The AWS-signed ARN of the IAM principal that requested the token.

          - `Azure object`

            Asserting party: the Azure subscription the organization is bound to.

            - `type: optional "azure"`

              default: azure

            - `subscription_id: string`

          - `Gcp object`

            Asserting party: the GCP project the organization is bound to.

            - `type: optional "gcp"`

              default: gcp

            - `project_number: string`

          - `Oidc object`

            Asserting party: a customer-registered OIDC federation issuer.

            - `type: optional "oidc"`

              default: oidc

            - `issuer: optional string or null`

              The federation issuer's URL. Null when the presented credential failed verification.

        - `ip_address: optional string or null`

        - `subject: optional string or null`

          The provider's verified identifier for the caller; its form depends on the provider.

        - `user_agent: optional string or null`

      - `AttestedDeviceActor object`

        An attested mobile device authenticated via Apple App Attest.

        - `type: optional "attested_device_actor"`

          default: attested_device_actor

        - `external_client_id: string`

        - `kid_hash: string`

        - `ip_address: optional string or null`

        - `user_agent: optional string or null`

    - `claude_project_tag_key_id: string`

      Tagged ID of the tag key, e.g. "tkey_01Ab...".

    - `id: optional string`

      Unique identifier for the activity e.g. 'activity_abcd1234'

    - `created_at: optional string`

      When this activity occurred.

      format: date-time

    - `organization_id: optional string or null`

      Organization ID this activity is associated with

    - `organization_uuid: optional string or null`

      Organization UUID where the activity occurred. Null when the activity is not tied to an organization (for example, login and logout events or calls to the Compliance API).

  - `ClaudeProjectTagKeyUpdated object`

    A tag key for Claude projects was archived or made active again, its setting for asking for a value on new projects or for allowing or requiring the key on chats and sessions was changed, or it was switched between accepting any value and accepting only values from its list.

    - `type: optional "claude_project_tag_key_updated"`

      default: claude_project_tag_key_updated

    - `action: "allow_on_chats_and_sessions_updated" or "allowed_values_changed" or "archived" or 4 more`

      What changed: "archived" (the key can no longer be given a new value on a project, and projects keep the value they have), "unarchived" (the archived key is active again), "prompt_on_new_projects_updated" (the setting for asking for a value on new projects was changed), "allow_on_chats_and_sessions_updated" (the setting for allowing the key on chats and sessions was changed), "require_on_chats_and_sessions_updated" (the setting for requiring the key on chats and sessions was changed) or "allowed_values_changed" (the key was switched between accepting any value and accepting only values from its list).

      - `"allow_on_chats_and_sessions_updated"`

      - `"allowed_values_changed"`

      - `"archived"`

      - `"prompt_on_new_projects_updated"`

      - `"require_on_chats_and_sessions_updated"`

      - `"unarchived"`

      - `"unspecified"`

    - `actor: APIActor or UserActor or UnauthenticatedUserActor or 9 more`

      - `APIActor object`

        - `type: optional "api_actor"`

          default: api_actor

        - `api_key_id: string`

        - `ip_address: string`

        - `user_agent: string`

      - `UserActor object`

        - `type: optional "user_actor"`

          default: user_actor

        - `email_address: string`

          format: email

        - `ip_address: string`

        - `user_agent: string`

        - `user_id: string`

      - `UnauthenticatedUserActor object`

        - `type: optional "unauthenticated_user_actor"`

          default: unauthenticated_user_actor

        - `ip_address: string`

        - `user_agent: string`

        - `unauthenticated_email_address: optional string or null`

          format: email

      - `AnthropicActor object`

        - `type: optional "anthropic_actor"`

          default: anthropic_actor

        - `email_address: optional string or null`

          format: email

      - `SystemActor object`

        Automated background processing performed by Anthropic systems, acting
        without a user or customer credential.

        - `type: optional "system_actor"`

          default: system_actor

        - `service: optional string or null`

          Name of the automated process that performed the action, when known.

      - `AgentActor object`

        An agent acting under its own identity rather than a user's.

        - `type: optional "agent_actor"`

          default: agent_actor

        - `agent_id: string`

          The agent's ID, such as "cagt_01HX...".

      - `AdminAPIKeyActor object`

        - `type: optional "admin_api_key_actor"`

          default: admin_api_key_actor

        - `admin_api_key_id: string`

        - `ip_address: string`

        - `user_agent: string`

      - `ServiceAccountActor object`

        - `type: optional "service_account_actor"`

          default: service_account_actor

        - `ip_address: string`

        - `service_account_id: string`

        - `user_agent: string`

      - `ScimDirectorySyncActor object`

        - `type: optional "scim_directory_sync_actor"`

          default: scim_directory_sync_actor

        - `directory_id: string`

        - `workos_event_id: string`

        - `idp_connection_type: optional string or null`

      - `FederatedIdentityActor object`

        A federated external workload authenticated via a verified OIDC token.

        Carries the verified issuer, subject, and audience claims from the
        presented JWT.

        - `type: optional "federated_identity_actor"`

          default: federated_identity_actor

        - `issuer: string`

        - `subject: string`

        - `audience: optional array of string`

        - `ip_address: optional string or null`

        - `user_agent: optional string or null`

      - `FederatedActor object`

        An external identity asserted by a trusted provider — a cloud-provider
        gateway or a customer-registered federation issuer — acting without an
        Anthropic-provisioned account or service account.

        - `type: optional "federated_actor"`

          default: federated_actor

        - `provider: Aws or Azure or Gcp or Oidc`

          - `Aws object`

            Asserting party: the AWS account the organization is bound to.

            - `type: optional "aws"`

              default: aws

            - `account_id: string`

            - `signed_principal: string`

              The AWS-signed ARN of the IAM principal that requested the token.

          - `Azure object`

            Asserting party: the Azure subscription the organization is bound to.

            - `type: optional "azure"`

              default: azure

            - `subscription_id: string`

          - `Gcp object`

            Asserting party: the GCP project the organization is bound to.

            - `type: optional "gcp"`

              default: gcp

            - `project_number: string`

          - `Oidc object`

            Asserting party: a customer-registered OIDC federation issuer.

            - `type: optional "oidc"`

              default: oidc

            - `issuer: optional string or null`

              The federation issuer's URL. Null when the presented credential failed verification.

        - `ip_address: optional string or null`

        - `subject: optional string or null`

          The provider's verified identifier for the caller; its form depends on the provider.

        - `user_agent: optional string or null`

      - `AttestedDeviceActor object`

        An attested mobile device authenticated via Apple App Attest.

        - `type: optional "attested_device_actor"`

          default: attested_device_actor

        - `external_client_id: string`

        - `kid_hash: string`

        - `ip_address: optional string or null`

        - `user_agent: optional string or null`

    - `claude_project_tag_key_id: string`

      Tagged ID of the tag key, e.g. "tkey_01Ab...".

    - `id: optional string`

      Unique identifier for the activity e.g. 'activity_abcd1234'

    - `allow_on_chats_and_sessions: optional boolean or null`

      True when people can now put this key on chats and sessions; null unless action is "allow_on_chats_and_sessions_updated".

    - `allowed_values_type: optional "any" or "list" or "unspecified" or null`

      Which values the key accepts after the change: "any" (a value need not be on the key's list) or "list" (only values from the key's list); present only when action is "allowed_values_changed".

      - `"any"`

      - `"list"`

      - `"unspecified"`

    - `created_at: optional string`

      When this activity occurred.

      format: date-time

    - `organization_id: optional string or null`

      Organization ID this activity is associated with

    - `organization_uuid: optional string or null`

      Organization UUID where the activity occurred. Null when the activity is not tied to an organization (for example, login and logout events or calls to the Compliance API).

    - `prompt_on_new_projects: optional boolean or null`

      True when someone creating a project is now asked for a value for this key; present only when action is "prompt_on_new_projects_updated" or "unarchived".

    - `require_on_chats_and_sessions: optional boolean or null`

      True when an admin now requires this key on chats and sessions; null unless action is "require_on_chats_and_sessions_updated".

  - `ClaudeProjectTagKeyValuesUpdated object`

    Values were added to, put back on or archived from the list of values a tag key for Claude projects accepts.

    - `type: optional "claude_project_tag_key_values_updated"`

      default: claude_project_tag_key_values_updated

    - `actor: APIActor or UserActor or UnauthenticatedUserActor or 9 more`

      - `APIActor object`

        - `type: optional "api_actor"`

          default: api_actor

        - `api_key_id: string`

        - `ip_address: string`

        - `user_agent: string`

      - `UserActor object`

        - `type: optional "user_actor"`

          default: user_actor

        - `email_address: string`

          format: email

        - `ip_address: string`

        - `user_agent: string`

        - `user_id: string`

      - `UnauthenticatedUserActor object`

        - `type: optional "unauthenticated_user_actor"`

          default: unauthenticated_user_actor

        - `ip_address: string`

        - `user_agent: string`

        - `unauthenticated_email_address: optional string or null`

          format: email

      - `AnthropicActor object`

        - `type: optional "anthropic_actor"`

          default: anthropic_actor

        - `email_address: optional string or null`

          format: email

      - `SystemActor object`

        Automated background processing performed by Anthropic systems, acting
        without a user or customer credential.

        - `type: optional "system_actor"`

          default: system_actor

        - `service: optional string or null`

          Name of the automated process that performed the action, when known.

      - `AgentActor object`

        An agent acting under its own identity rather than a user's.

        - `type: optional "agent_actor"`

          default: agent_actor

        - `agent_id: string`

          The agent's ID, such as "cagt_01HX...".

      - `AdminAPIKeyActor object`

        - `type: optional "admin_api_key_actor"`

          default: admin_api_key_actor

        - `admin_api_key_id: string`

        - `ip_address: string`

        - `user_agent: string`

      - `ServiceAccountActor object`

        - `type: optional "service_account_actor"`

          default: service_account_actor

        - `ip_address: string`

        - `service_account_id: string`

        - `user_agent: string`

      - `ScimDirectorySyncActor object`

        - `type: optional "scim_directory_sync_actor"`

          default: scim_directory_sync_actor

        - `directory_id: string`

        - `workos_event_id: string`

        - `idp_connection_type: optional string or null`

      - `FederatedIdentityActor object`

        A federated external workload authenticated via a verified OIDC token.

        Carries the verified issuer, subject, and audience claims from the
        presented JWT.

        - `type: optional "federated_identity_actor"`

          default: federated_identity_actor

        - `issuer: string`

        - `subject: string`

        - `audience: optional array of string`

        - `ip_address: optional string or null`

        - `user_agent: optional string or null`

      - `FederatedActor object`

        An external identity asserted by a trusted provider — a cloud-provider
        gateway or a customer-registered federation issuer — acting without an
        Anthropic-provisioned account or service account.

        - `type: optional "federated_actor"`

          default: federated_actor

        - `provider: Aws or Azure or Gcp or Oidc`

          - `Aws object`

            Asserting party: the AWS account the organization is bound to.

            - `type: optional "aws"`

              default: aws

            - `account_id: string`

            - `signed_principal: string`

              The AWS-signed ARN of the IAM principal that requested the token.

          - `Azure object`

            Asserting party: the Azure subscription the organization is bound to.

            - `type: optional "azure"`

              default: azure

            - `subscription_id: string`

          - `Gcp object`

            Asserting party: the GCP project the organization is bound to.

            - `type: optional "gcp"`

              default: gcp

            - `project_number: string`

          - `Oidc object`

            Asserting party: a customer-registered OIDC federation issuer.

            - `type: optional "oidc"`

              default: oidc

            - `issuer: optional string or null`

              The federation issuer's URL. Null when the presented credential failed verification.

        - `ip_address: optional string or null`

        - `subject: optional string or null`

          The provider's verified identifier for the caller; its form depends on the provider.

        - `user_agent: optional string or null`

      - `AttestedDeviceActor object`

        An attested mobile device authenticated via Apple App Attest.

        - `type: optional "attested_device_actor"`

          default: attested_device_actor

        - `external_client_id: string`

        - `kid_hash: string`

        - `ip_address: optional string or null`

        - `user_agent: optional string or null`

    - `added_count: number`

      Number of values added to the list.

    - `archived_count: number`

      Number of values archived from the list.

    - `claude_project_tag_key_id: string`

      Tagged ID of the tag key whose list changed, e.g. "tkey_01Ab...".

    - `unarchived_count: number`

      Number of archived values put back on the list.

    - `id: optional string`

      Unique identifier for the activity e.g. 'activity_abcd1234'

    - `created_at: optional string`

      When this activity occurred.

      format: date-time

    - `organization_id: optional string or null`

      Organization ID this activity is associated with

    - `organization_uuid: optional string or null`

      Organization UUID where the activity occurred. Null when the activity is not tied to an organization (for example, login and logout events or calls to the Compliance API).

  - `ClaudeProjectTagsUpdated object`

    The tags on a Claude project were changed: a value was set or changed for some tag keys, or removed for others.

    - `type: optional "claude_project_tags_updated"`

      default: claude_project_tags_updated

    - `actor: APIActor or UserActor or UnauthenticatedUserActor or 9 more`

      - `APIActor object`

        - `type: optional "api_actor"`

          default: api_actor

        - `api_key_id: string`

        - `ip_address: string`

        - `user_agent: string`

      - `UserActor object`

        - `type: optional "user_actor"`

          default: user_actor

        - `email_address: string`

          format: email

        - `ip_address: string`

        - `user_agent: string`

        - `user_id: string`

      - `UnauthenticatedUserActor object`

        - `type: optional "unauthenticated_user_actor"`

          default: unauthenticated_user_actor

        - `ip_address: string`

        - `user_agent: string`

        - `unauthenticated_email_address: optional string or null`

          format: email

      - `AnthropicActor object`

        - `type: optional "anthropic_actor"`

          default: anthropic_actor

        - `email_address: optional string or null`

          format: email

      - `SystemActor object`

        Automated background processing performed by Anthropic systems, acting
        without a user or customer credential.

        - `type: optional "system_actor"`

          default: system_actor

        - `service: optional string or null`

          Name of the automated process that performed the action, when known.

      - `AgentActor object`

        An agent acting under its own identity rather than a user's.

        - `type: optional "agent_actor"`

          default: agent_actor

        - `agent_id: string`

          The agent's ID, such as "cagt_01HX...".

      - `AdminAPIKeyActor object`

        - `type: optional "admin_api_key_actor"`

          default: admin_api_key_actor

        - `admin_api_key_id: string`

        - `ip_address: string`

        - `user_agent: string`

      - `ServiceAccountActor object`

        - `type: optional "service_account_actor"`

          default: service_account_actor

        - `ip_address: string`

        - `service_account_id: string`

        - `user_agent: string`

      - `ScimDirectorySyncActor object`

        - `type: optional "scim_directory_sync_actor"`

          default: scim_directory_sync_actor

        - `directory_id: string`

        - `workos_event_id: string`

        - `idp_connection_type: optional string or null`

      - `FederatedIdentityActor object`

        A federated external workload authenticated via a verified OIDC token.

        Carries the verified issuer, subject, and audience claims from the
        presented JWT.

        - `type: optional "federated_identity_actor"`

          default: federated_identity_actor

        - `issuer: string`

        - `subject: string`

        - `audience: optional array of string`

        - `ip_address: optional string or null`

        - `user_agent: optional string or null`

      - `FederatedActor object`

        An external identity asserted by a trusted provider — a cloud-provider
        gateway or a customer-registered federation issuer — acting without an
        Anthropic-provisioned account or service account.

        - `type: optional "federated_actor"`

          default: federated_actor

        - `provider: Aws or Azure or Gcp or Oidc`

          - `Aws object`

            Asserting party: the AWS account the organization is bound to.

            - `type: optional "aws"`

              default: aws

            - `account_id: string`

            - `signed_principal: string`

              The AWS-signed ARN of the IAM principal that requested the token.

          - `Azure object`

            Asserting party: the Azure subscription the organization is bound to.

            - `type: optional "azure"`

              default: azure

            - `subscription_id: string`

          - `Gcp object`

            Asserting party: the GCP project the organization is bound to.

            - `type: optional "gcp"`

              default: gcp

            - `project_number: string`

          - `Oidc object`

            Asserting party: a customer-registered OIDC federation issuer.

            - `type: optional "oidc"`

              default: oidc

            - `issuer: optional string or null`

              The federation issuer's URL. Null when the presented credential failed verification.

        - `ip_address: optional string or null`

        - `subject: optional string or null`

          The provider's verified identifier for the caller; its form depends on the provider.

        - `user_agent: optional string or null`

      - `AttestedDeviceActor object`

        An attested mobile device authenticated via Apple App Attest.

        - `type: optional "attested_device_actor"`

          default: attested_device_actor

        - `external_client_id: string`

        - `kid_hash: string`

        - `ip_address: optional string or null`

        - `user_agent: optional string or null`

    - `claude_project_id: string`

      Tagged ID of the project.

    - `id: optional string`

      Unique identifier for the activity e.g. 'activity_abcd1234'

    - `created_at: optional string`

      When this activity occurred.

      format: date-time

    - `organization_id: optional string or null`

      Organization ID this activity is associated with

    - `organization_uuid: optional string or null`

      Organization UUID where the activity occurred. Null when the activity is not tied to an organization (for example, login and logout events or calls to the Compliance API).

    - `removed_claude_project_tag_key_ids: optional array of string`

      Tagged IDs of the tag keys whose value was removed from the project.

    - `set_claude_project_tag_key_ids: optional array of string`

      Tagged IDs of the tag keys whose value on the project was set or changed.

  - `ClaudePublishedArtifactRestored object`

    A published artifact that Anthropic had unpublished was made available again by Anthropic, reversing any `claude_published_artifact_deleted` activity recorded for it.

    - `type: optional "claude_published_artifact_restored"`

      default: claude_published_artifact_restored

    - `actor: APIActor or UserActor or UnauthenticatedUserActor or 9 more`

      - `APIActor object`

        - `type: optional "api_actor"`

          default: api_actor

        - `api_key_id: string`

        - `ip_address: string`

        - `user_agent: string`

      - `UserActor object`

        - `type: optional "user_actor"`

          default: user_actor

        - `email_address: string`

          format: email

        - `ip_address: string`

        - `user_agent: string`

        - `user_id: string`

      - `UnauthenticatedUserActor object`

        - `type: optional "unauthenticated_user_actor"`

          default: unauthenticated_user_actor

        - `ip_address: string`

        - `user_agent: string`

        - `unauthenticated_email_address: optional string or null`

          format: email

      - `AnthropicActor object`

        - `type: optional "anthropic_actor"`

          default: anthropic_actor

        - `email_address: optional string or null`

          format: email

      - `SystemActor object`

        Automated background processing performed by Anthropic systems, acting
        without a user or customer credential.

        - `type: optional "system_actor"`

          default: system_actor

        - `service: optional string or null`

          Name of the automated process that performed the action, when known.

      - `AgentActor object`

        An agent acting under its own identity rather than a user's.

        - `type: optional "agent_actor"`

          default: agent_actor

        - `agent_id: string`

          The agent's ID, such as "cagt_01HX...".

      - `AdminAPIKeyActor object`

        - `type: optional "admin_api_key_actor"`

          default: admin_api_key_actor

        - `admin_api_key_id: string`

        - `ip_address: string`

        - `user_agent: string`

      - `ServiceAccountActor object`

        - `type: optional "service_account_actor"`

          default: service_account_actor

        - `ip_address: string`

        - `service_account_id: string`

        - `user_agent: string`

      - `ScimDirectorySyncActor object`

        - `type: optional "scim_directory_sync_actor"`

          default: scim_directory_sync_actor

        - `directory_id: string`

        - `workos_event_id: string`

        - `idp_connection_type: optional string or null`

      - `FederatedIdentityActor object`

        A federated external workload authenticated via a verified OIDC token.

        Carries the verified issuer, subject, and audience claims from the
        presented JWT.

        - `type: optional "federated_identity_actor"`

          default: federated_identity_actor

        - `issuer: string`

        - `subject: string`

        - `audience: optional array of string`

        - `ip_address: optional string or null`

        - `user_agent: optional string or null`

      - `FederatedActor object`

        An external identity asserted by a trusted provider — a cloud-provider
        gateway or a customer-registered federation issuer — acting without an
        Anthropic-provisioned account or service account.

        - `type: optional "federated_actor"`

          default: federated_actor

        - `provider: Aws or Azure or Gcp or Oidc`

          - `Aws object`

            Asserting party: the AWS account the organization is bound to.

            - `type: optional "aws"`

              default: aws

            - `account_id: string`

            - `signed_principal: string`

              The AWS-signed ARN of the IAM principal that requested the token.

          - `Azure object`

            Asserting party: the Azure subscription the organization is bound to.

            - `type: optional "azure"`

              default: azure

            - `subscription_id: string`

          - `Gcp object`

            Asserting party: the GCP project the organization is bound to.

            - `type: optional "gcp"`

              default: gcp

            - `project_number: string`

          - `Oidc object`

            Asserting party: a customer-registered OIDC federation issuer.

            - `type: optional "oidc"`

              default: oidc

            - `issuer: optional string or null`

              The federation issuer's URL. Null when the presented credential failed verification.

        - `ip_address: optional string or null`

        - `subject: optional string or null`

          The provider's verified identifier for the caller; its form depends on the provider.

        - `user_agent: optional string or null`

      - `AttestedDeviceActor object`

        An attested mobile device authenticated via Apple App Attest.

        - `type: optional "attested_device_actor"`

          default: attested_device_actor

        - `external_client_id: string`

        - `kid_hash: string`

        - `ip_address: optional string or null`

        - `user_agent: optional string or null`

    - `claude_published_artifact_id: string`

      The published artifact's identifier.

    - `id: optional string`

      Unique identifier for the activity e.g. 'activity_abcd1234'

    - `created_at: optional string`

      When this activity occurred.

      format: date-time

    - `organization_id: optional string or null`

      Organization ID this activity is associated with

    - `organization_uuid: optional string or null`

      Organization UUID where the activity occurred. Null when the activity is not tied to an organization (for example, login and logout events or calls to the Compliance API).

  - `ClaudeSecurityAccessTokenCreated object`

    A user created a personal access token for the Claude Security API.

    - `type: optional "claude_security_access_token_created"`

      default: claude_security_access_token_created

    - `actor: APIActor or UserActor or UnauthenticatedUserActor or 9 more`

      - `APIActor object`

        - `type: optional "api_actor"`

          default: api_actor

        - `api_key_id: string`

        - `ip_address: string`

        - `user_agent: string`

      - `UserActor object`

        - `type: optional "user_actor"`

          default: user_actor

        - `email_address: string`

          format: email

        - `ip_address: string`

        - `user_agent: string`

        - `user_id: string`

      - `UnauthenticatedUserActor object`

        - `type: optional "unauthenticated_user_actor"`

          default: unauthenticated_user_actor

        - `ip_address: string`

        - `user_agent: string`

        - `unauthenticated_email_address: optional string or null`

          format: email

      - `AnthropicActor object`

        - `type: optional "anthropic_actor"`

          default: anthropic_actor

        - `email_address: optional string or null`

          format: email

      - `SystemActor object`

        Automated background processing performed by Anthropic systems, acting
        without a user or customer credential.

        - `type: optional "system_actor"`

          default: system_actor

        - `service: optional string or null`

          Name of the automated process that performed the action, when known.

      - `AgentActor object`

        An agent acting under its own identity rather than a user's.

        - `type: optional "agent_actor"`

          default: agent_actor

        - `agent_id: string`

          The agent's ID, such as "cagt_01HX...".

      - `AdminAPIKeyActor object`

        - `type: optional "admin_api_key_actor"`

          default: admin_api_key_actor

        - `admin_api_key_id: string`

        - `ip_address: string`

        - `user_agent: string`

      - `ServiceAccountActor object`

        - `type: optional "service_account_actor"`

          default: service_account_actor

        - `ip_address: string`

        - `service_account_id: string`

        - `user_agent: string`

      - `ScimDirectorySyncActor object`

        - `type: optional "scim_directory_sync_actor"`

          default: scim_directory_sync_actor

        - `directory_id: string`

        - `workos_event_id: string`

        - `idp_connection_type: optional string or null`

      - `FederatedIdentityActor object`

        A federated external workload authenticated via a verified OIDC token.

        Carries the verified issuer, subject, and audience claims from the
        presented JWT.

        - `type: optional "federated_identity_actor"`

          default: federated_identity_actor

        - `issuer: string`

        - `subject: string`

        - `audience: optional array of string`

        - `ip_address: optional string or null`

        - `user_agent: optional string or null`

      - `FederatedActor object`

        An external identity asserted by a trusted provider — a cloud-provider
        gateway or a customer-registered federation issuer — acting without an
        Anthropic-provisioned account or service account.

        - `type: optional "federated_actor"`

          default: federated_actor

        - `provider: Aws or Azure or Gcp or Oidc`

          - `Aws object`

            Asserting party: the AWS account the organization is bound to.

            - `type: optional "aws"`

              default: aws

            - `account_id: string`

            - `signed_principal: string`

              The AWS-signed ARN of the IAM principal that requested the token.

          - `Azure object`

            Asserting party: the Azure subscription the organization is bound to.

            - `type: optional "azure"`

              default: azure

            - `subscription_id: string`

          - `Gcp object`

            Asserting party: the GCP project the organization is bound to.

            - `type: optional "gcp"`

              default: gcp

            - `project_number: string`

          - `Oidc object`

            Asserting party: a customer-registered OIDC federation issuer.

            - `type: optional "oidc"`

              default: oidc

            - `issuer: optional string or null`

              The federation issuer's URL. Null when the presented credential failed verification.

        - `ip_address: optional string or null`

        - `subject: optional string or null`

          The provider's verified identifier for the caller; its form depends on the provider.

        - `user_agent: optional string or null`

      - `AttestedDeviceActor object`

        An attested mobile device authenticated via Apple App Attest.

        - `type: optional "attested_device_actor"`

          default: attested_device_actor

        - `external_client_id: string`

        - `kid_hash: string`

        - `ip_address: optional string or null`

        - `user_agent: optional string or null`

    - `token_id: string`

      Tagged ID of the created token, e.g. "sctk_...". The token itself is never recorded.

    - `id: optional string`

      Unique identifier for the activity e.g. 'activity_abcd1234'

    - `created_at: optional string`

      When this activity occurred.

      format: date-time

    - `expires_at: optional string or null`

      When the token expires.

      format: date-time

    - `organization_id: optional string or null`

      Organization ID this activity is associated with

    - `organization_uuid: optional string or null`

      Organization UUID where the activity occurred. Null when the activity is not tied to an organization (for example, login and logout events or calls to the Compliance API).

  - `ClaudeSecurityAccessTokenRevoked object`

    A user revoked one of their personal access tokens for the Claude Security API. Some revocations are not recorded, such as those made outside Claude Security.

    - `type: optional "claude_security_access_token_revoked"`

      default: claude_security_access_token_revoked

    - `actor: APIActor or UserActor or UnauthenticatedUserActor or 9 more`

      - `APIActor object`

        - `type: optional "api_actor"`

          default: api_actor

        - `api_key_id: string`

        - `ip_address: string`

        - `user_agent: string`

      - `UserActor object`

        - `type: optional "user_actor"`

          default: user_actor

        - `email_address: string`

          format: email

        - `ip_address: string`

        - `user_agent: string`

        - `user_id: string`

      - `UnauthenticatedUserActor object`

        - `type: optional "unauthenticated_user_actor"`

          default: unauthenticated_user_actor

        - `ip_address: string`

        - `user_agent: string`

        - `unauthenticated_email_address: optional string or null`

          format: email

      - `AnthropicActor object`

        - `type: optional "anthropic_actor"`

          default: anthropic_actor

        - `email_address: optional string or null`

          format: email

      - `SystemActor object`

        Automated background processing performed by Anthropic systems, acting
        without a user or customer credential.

        - `type: optional "system_actor"`

          default: system_actor

        - `service: optional string or null`

          Name of the automated process that performed the action, when known.

      - `AgentActor object`

        An agent acting under its own identity rather than a user's.

        - `type: optional "agent_actor"`

          default: agent_actor

        - `agent_id: string`

          The agent's ID, such as "cagt_01HX...".

      - `AdminAPIKeyActor object`

        - `type: optional "admin_api_key_actor"`

          default: admin_api_key_actor

        - `admin_api_key_id: string`

        - `ip_address: string`

        - `user_agent: string`

      - `ServiceAccountActor object`

        - `type: optional "service_account_actor"`

          default: service_account_actor

        - `ip_address: string`

        - `service_account_id: string`

        - `user_agent: string`

      - `ScimDirectorySyncActor object`

        - `type: optional "scim_directory_sync_actor"`

          default: scim_directory_sync_actor

        - `directory_id: string`

        - `workos_event_id: string`

        - `idp_connection_type: optional string or null`

      - `FederatedIdentityActor object`

        A federated external workload authenticated via a verified OIDC token.

        Carries the verified issuer, subject, and audience claims from the
        presented JWT.

        - `type: optional "federated_identity_actor"`

          default: federated_identity_actor

        - `issuer: string`

        - `subject: string`

        - `audience: optional array of string`

        - `ip_address: optional string or null`

        - `user_agent: optional string or null`

      - `FederatedActor object`

        An external identity asserted by a trusted provider — a cloud-provider
        gateway or a customer-registered federation issuer — acting without an
        Anthropic-provisioned account or service account.

        - `type: optional "federated_actor"`

          default: federated_actor

        - `provider: Aws or Azure or Gcp or Oidc`

          - `Aws object`

            Asserting party: the AWS account the organization is bound to.

            - `type: optional "aws"`

              default: aws

            - `account_id: string`

            - `signed_principal: string`

              The AWS-signed ARN of the IAM principal that requested the token.

          - `Azure object`

            Asserting party: the Azure subscription the organization is bound to.

            - `type: optional "azure"`

              default: azure

            - `subscription_id: string`

          - `Gcp object`

            Asserting party: the GCP project the organization is bound to.

            - `type: optional "gcp"`

              default: gcp

            - `project_number: string`

          - `Oidc object`

            Asserting party: a customer-registered OIDC federation issuer.

            - `type: optional "oidc"`

              default: oidc

            - `issuer: optional string or null`

              The federation issuer's URL. Null when the presented credential failed verification.

        - `ip_address: optional string or null`

        - `subject: optional string or null`

          The provider's verified identifier for the caller; its form depends on the provider.

        - `user_agent: optional string or null`

      - `AttestedDeviceActor object`

        An attested mobile device authenticated via Apple App Attest.

        - `type: optional "attested_device_actor"`

          default: attested_device_actor

        - `external_client_id: string`

        - `kid_hash: string`

        - `ip_address: optional string or null`

        - `user_agent: optional string or null`

    - `token_id: string`

      Tagged ID of the revoked token, e.g. "sctk_...".

    - `id: optional string`

      Unique identifier for the activity e.g. 'activity_abcd1234'

    - `created_at: optional string`

      When this activity occurred.

      format: date-time

    - `organization_id: optional string or null`

      Organization ID this activity is associated with

    - `organization_uuid: optional string or null`

      Organization UUID where the activity occurred. Null when the activity is not tied to an organization (for example, login and logout events or calls to the Compliance API).

  - `ClaudeSecurityFindingDeleted object`

    A Claude Security finding was permanently deleted by a user.

    - `type: optional "claude_security_finding_deleted"`

      default: claude_security_finding_deleted

    - `actor: APIActor or UserActor or UnauthenticatedUserActor or 9 more`

      - `APIActor object`

        - `type: optional "api_actor"`

          default: api_actor

        - `api_key_id: string`

        - `ip_address: string`

        - `user_agent: string`

      - `UserActor object`

        - `type: optional "user_actor"`

          default: user_actor

        - `email_address: string`

          format: email

        - `ip_address: string`

        - `user_agent: string`

        - `user_id: string`

      - `UnauthenticatedUserActor object`

        - `type: optional "unauthenticated_user_actor"`

          default: unauthenticated_user_actor

        - `ip_address: string`

        - `user_agent: string`

        - `unauthenticated_email_address: optional string or null`

          format: email

      - `AnthropicActor object`

        - `type: optional "anthropic_actor"`

          default: anthropic_actor

        - `email_address: optional string or null`

          format: email

      - `SystemActor object`

        Automated background processing performed by Anthropic systems, acting
        without a user or customer credential.

        - `type: optional "system_actor"`

          default: system_actor

        - `service: optional string or null`

          Name of the automated process that performed the action, when known.

      - `AgentActor object`

        An agent acting under its own identity rather than a user's.

        - `type: optional "agent_actor"`

          default: agent_actor

        - `agent_id: string`

          The agent's ID, such as "cagt_01HX...".

      - `AdminAPIKeyActor object`

        - `type: optional "admin_api_key_actor"`

          default: admin_api_key_actor

        - `admin_api_key_id: string`

        - `ip_address: string`

        - `user_agent: string`

      - `ServiceAccountActor object`

        - `type: optional "service_account_actor"`

          default: service_account_actor

        - `ip_address: string`

        - `service_account_id: string`

        - `user_agent: string`

      - `ScimDirectorySyncActor object`

        - `type: optional "scim_directory_sync_actor"`

          default: scim_directory_sync_actor

        - `directory_id: string`

        - `workos_event_id: string`

        - `idp_connection_type: optional string or null`

      - `FederatedIdentityActor object`

        A federated external workload authenticated via a verified OIDC token.

        Carries the verified issuer, subject, and audience claims from the
        presented JWT.

        - `type: optional "federated_identity_actor"`

          default: federated_identity_actor

        - `issuer: string`

        - `subject: string`

        - `audience: optional array of string`

        - `ip_address: optional string or null`

        - `user_agent: optional string or null`

      - `FederatedActor object`

        An external identity asserted by a trusted provider — a cloud-provider
        gateway or a customer-registered federation issuer — acting without an
        Anthropic-provisioned account or service account.

        - `type: optional "federated_actor"`

          default: federated_actor

        - `provider: Aws or Azure or Gcp or Oidc`

          - `Aws object`

            Asserting party: the AWS account the organization is bound to.

            - `type: optional "aws"`

              default: aws

            - `account_id: string`

            - `signed_principal: string`

              The AWS-signed ARN of the IAM principal that requested the token.

          - `Azure object`

            Asserting party: the Azure subscription the organization is bound to.

            - `type: optional "azure"`

              default: azure

            - `subscription_id: string`

          - `Gcp object`

            Asserting party: the GCP project the organization is bound to.

            - `type: optional "gcp"`

              default: gcp

            - `project_number: string`

          - `Oidc object`

            Asserting party: a customer-registered OIDC federation issuer.

            - `type: optional "oidc"`

              default: oidc

            - `issuer: optional string or null`

              The federation issuer's URL. Null when the presented credential failed verification.

        - `ip_address: optional string or null`

        - `subject: optional string or null`

          The provider's verified identifier for the caller; its form depends on the provider.

        - `user_agent: optional string or null`

      - `AttestedDeviceActor object`

        An attested mobile device authenticated via Apple App Attest.

        - `type: optional "attested_device_actor"`

          default: attested_device_actor

        - `external_client_id: string`

        - `kid_hash: string`

        - `ip_address: optional string or null`

        - `user_agent: optional string or null`

    - `finding_id: string`

      The finding that was deleted, e.g. "find_...".

    - `scan_project_id: string`

      The scan project the finding belonged to, e.g. "spj_...".

    - `id: optional string`

      Unique identifier for the activity e.g. 'activity_abcd1234'

    - `access_via: optional "member" or "organization_admin" or "organization_capability" or 3 more or null`

      How the actor was authorized to make this change: "owner" (the scan project's owner), "member" (an individually added member), "organization_share" (the project is shared with the actor's organization), "organization_admin" (an administrator of the organization's security scanning), or "organization_capability" (one of the organization's all-projects capabilities, such as "Manage all projects", which apply to every project in their workspace). Absent when no project relationship was involved; events recorded before this field was introduced omit it.

      - `"member"`

      - `"organization_admin"`

      - `"organization_capability"`

      - `"organization_share"`

      - `"owner"`

      - `"unspecified"`

    - `created_at: optional string`

      When this activity occurred.

      format: date-time

    - `organization_id: optional string or null`

      Organization ID this activity is associated with

    - `organization_uuid: optional string or null`

      Organization UUID where the activity occurred. Null when the activity is not tied to an organization (for example, login and logout events or calls to the Compliance API).

  - `ClaudeSecurityFindingUpdated object`

    A Claude Security finding was resolved or reopened by a user, or by an automated Claude Security process (a system actor whose service field names the process).

    - `type: optional "claude_security_finding_updated"`

      default: claude_security_finding_updated

    - `action: "reopened" or "resolved" or "unspecified"`

      The state change applied to the finding.

      - `"reopened"`

      - `"resolved"`

      - `"unspecified"`

    - `actor: APIActor or UserActor or UnauthenticatedUserActor or 9 more`

      - `APIActor object`

        - `type: optional "api_actor"`

          default: api_actor

        - `api_key_id: string`

        - `ip_address: string`

        - `user_agent: string`

      - `UserActor object`

        - `type: optional "user_actor"`

          default: user_actor

        - `email_address: string`

          format: email

        - `ip_address: string`

        - `user_agent: string`

        - `user_id: string`

      - `UnauthenticatedUserActor object`

        - `type: optional "unauthenticated_user_actor"`

          default: unauthenticated_user_actor

        - `ip_address: string`

        - `user_agent: string`

        - `unauthenticated_email_address: optional string or null`

          format: email

      - `AnthropicActor object`

        - `type: optional "anthropic_actor"`

          default: anthropic_actor

        - `email_address: optional string or null`

          format: email

      - `SystemActor object`

        Automated background processing performed by Anthropic systems, acting
        without a user or customer credential.

        - `type: optional "system_actor"`

          default: system_actor

        - `service: optional string or null`

          Name of the automated process that performed the action, when known.

      - `AgentActor object`

        An agent acting under its own identity rather than a user's.

        - `type: optional "agent_actor"`

          default: agent_actor

        - `agent_id: string`

          The agent's ID, such as "cagt_01HX...".

      - `AdminAPIKeyActor object`

        - `type: optional "admin_api_key_actor"`

          default: admin_api_key_actor

        - `admin_api_key_id: string`

        - `ip_address: string`

        - `user_agent: string`

      - `ServiceAccountActor object`

        - `type: optional "service_account_actor"`

          default: service_account_actor

        - `ip_address: string`

        - `service_account_id: string`

        - `user_agent: string`

      - `ScimDirectorySyncActor object`

        - `type: optional "scim_directory_sync_actor"`

          default: scim_directory_sync_actor

        - `directory_id: string`

        - `workos_event_id: string`

        - `idp_connection_type: optional string or null`

      - `FederatedIdentityActor object`

        A federated external workload authenticated via a verified OIDC token.

        Carries the verified issuer, subject, and audience claims from the
        presented JWT.

        - `type: optional "federated_identity_actor"`

          default: federated_identity_actor

        - `issuer: string`

        - `subject: string`

        - `audience: optional array of string`

        - `ip_address: optional string or null`

        - `user_agent: optional string or null`

      - `FederatedActor object`

        An external identity asserted by a trusted provider — a cloud-provider
        gateway or a customer-registered federation issuer — acting without an
        Anthropic-provisioned account or service account.

        - `type: optional "federated_actor"`

          default: federated_actor

        - `provider: Aws or Azure or Gcp or Oidc`

          - `Aws object`

            Asserting party: the AWS account the organization is bound to.

            - `type: optional "aws"`

              default: aws

            - `account_id: string`

            - `signed_principal: string`

              The AWS-signed ARN of the IAM principal that requested the token.

          - `Azure object`

            Asserting party: the Azure subscription the organization is bound to.

            - `type: optional "azure"`

              default: azure

            - `subscription_id: string`

          - `Gcp object`

            Asserting party: the GCP project the organization is bound to.

            - `type: optional "gcp"`

              default: gcp

            - `project_number: string`

          - `Oidc object`

            Asserting party: a customer-registered OIDC federation issuer.

            - `type: optional "oidc"`

              default: oidc

            - `issuer: optional string or null`

              The federation issuer's URL. Null when the presented credential failed verification.

        - `ip_address: optional string or null`

        - `subject: optional string or null`

          The provider's verified identifier for the caller; its form depends on the provider.

        - `user_agent: optional string or null`

      - `AttestedDeviceActor object`

        An attested mobile device authenticated via Apple App Attest.

        - `type: optional "attested_device_actor"`

          default: attested_device_actor

        - `external_client_id: string`

        - `kid_hash: string`

        - `ip_address: optional string or null`

        - `user_agent: optional string or null`

    - `finding_id: string`

      The finding that was acted on, e.g. "find_...".

    - `scan_project_id: string`

      The scan project the finding belongs to, e.g. "spj_...".

    - `id: optional string`

      Unique identifier for the activity e.g. 'activity_abcd1234'

    - `access_via: optional "member" or "organization_admin" or "organization_capability" or 3 more or null`

      How the actor was authorized to make this change: "owner" (the scan project's owner), "member" (an individually added member), "organization_share" (the project is shared with the actor's organization), "organization_admin" (an administrator of the organization's security scanning), or "organization_capability" (one of the organization's all-projects capabilities, such as "Manage all projects", which apply to every project in their workspace). Absent when the change was made by an automated process, or when no project relationship was involved; events recorded before this field was introduced omit it.

      - `"member"`

      - `"organization_admin"`

      - `"organization_capability"`

      - `"organization_share"`

      - `"owner"`

      - `"unspecified"`

    - `created_at: optional string`

      When this activity occurred.

      format: date-time

    - `organization_id: optional string or null`

      Organization ID this activity is associated with

    - `organization_uuid: optional string or null`

      Organization UUID where the activity occurred. Null when the activity is not tied to an organization (for example, login and logout events or calls to the Compliance API).

    - `resolution_reason: optional string or null`

      The categorized reason the finding was resolved: "false_positive", "accepted_risk", "fixed", "duplicate", or "other". Set only when the action is "resolved".

  - `ClaudeSecurityKnowledgeDocumentCreated object`

    A knowledge document was created in a Claude Security scan project.

    - `type: optional "claude_security_knowledge_document_created"`

      default: claude_security_knowledge_document_created

    - `actor: APIActor or UserActor or UnauthenticatedUserActor or 9 more`

      - `APIActor object`

        - `type: optional "api_actor"`

          default: api_actor

        - `api_key_id: string`

        - `ip_address: string`

        - `user_agent: string`

      - `UserActor object`

        - `type: optional "user_actor"`

          default: user_actor

        - `email_address: string`

          format: email

        - `ip_address: string`

        - `user_agent: string`

        - `user_id: string`

      - `UnauthenticatedUserActor object`

        - `type: optional "unauthenticated_user_actor"`

          default: unauthenticated_user_actor

        - `ip_address: string`

        - `user_agent: string`

        - `unauthenticated_email_address: optional string or null`

          format: email

      - `AnthropicActor object`

        - `type: optional "anthropic_actor"`

          default: anthropic_actor

        - `email_address: optional string or null`

          format: email

      - `SystemActor object`

        Automated background processing performed by Anthropic systems, acting
        without a user or customer credential.

        - `type: optional "system_actor"`

          default: system_actor

        - `service: optional string or null`

          Name of the automated process that performed the action, when known.

      - `AgentActor object`

        An agent acting under its own identity rather than a user's.

        - `type: optional "agent_actor"`

          default: agent_actor

        - `agent_id: string`

          The agent's ID, such as "cagt_01HX...".

      - `AdminAPIKeyActor object`

        - `type: optional "admin_api_key_actor"`

          default: admin_api_key_actor

        - `admin_api_key_id: string`

        - `ip_address: string`

        - `user_agent: string`

      - `ServiceAccountActor object`

        - `type: optional "service_account_actor"`

          default: service_account_actor

        - `ip_address: string`

        - `service_account_id: string`

        - `user_agent: string`

      - `ScimDirectorySyncActor object`

        - `type: optional "scim_directory_sync_actor"`

          default: scim_directory_sync_actor

        - `directory_id: string`

        - `workos_event_id: string`

        - `idp_connection_type: optional string or null`

      - `FederatedIdentityActor object`

        A federated external workload authenticated via a verified OIDC token.

        Carries the verified issuer, subject, and audience claims from the
        presented JWT.

        - `type: optional "federated_identity_actor"`

          default: federated_identity_actor

        - `issuer: string`

        - `subject: string`

        - `audience: optional array of string`

        - `ip_address: optional string or null`

        - `user_agent: optional string or null`

      - `FederatedActor object`

        An external identity asserted by a trusted provider — a cloud-provider
        gateway or a customer-registered federation issuer — acting without an
        Anthropic-provisioned account or service account.

        - `type: optional "federated_actor"`

          default: federated_actor

        - `provider: Aws or Azure or Gcp or Oidc`

          - `Aws object`

            Asserting party: the AWS account the organization is bound to.

            - `type: optional "aws"`

              default: aws

            - `account_id: string`

            - `signed_principal: string`

              The AWS-signed ARN of the IAM principal that requested the token.

          - `Azure object`

            Asserting party: the Azure subscription the organization is bound to.

            - `type: optional "azure"`

              default: azure

            - `subscription_id: string`

          - `Gcp object`

            Asserting party: the GCP project the organization is bound to.

            - `type: optional "gcp"`

              default: gcp

            - `project_number: string`

          - `Oidc object`

            Asserting party: a customer-registered OIDC federation issuer.

            - `type: optional "oidc"`

              default: oidc

            - `issuer: optional string or null`

              The federation issuer's URL. Null when the presented credential failed verification.

        - `ip_address: optional string or null`

        - `subject: optional string or null`

          The provider's verified identifier for the caller; its form depends on the provider.

        - `user_agent: optional string or null`

      - `AttestedDeviceActor object`

        An attested mobile device authenticated via Apple App Attest.

        - `type: optional "attested_device_actor"`

          default: attested_device_actor

        - `external_client_id: string`

        - `kid_hash: string`

        - `ip_address: optional string or null`

        - `user_agent: optional string or null`

    - `memory_id: string`

      The memory ID of the knowledge document that was created, e.g. "mem_...".

    - `scan_project_id: string`

      The scan project the document belongs to, e.g. "spj_...".

    - `workspace_id: string`

      The workspace the scan project belongs to, e.g. "wrkspc_...".

    - `id: optional string`

      Unique identifier for the activity e.g. 'activity_abcd1234'

    - `access_via: optional "member" or "organization_admin" or "organization_capability" or 3 more or null`

      How the actor was authorized to make this change: "owner" (the scan project's owner), "member" (an individually added member), "organization_share" (the project is shared with the actor's organization), "organization_admin" (an administrator of the organization's security scanning), or "organization_capability" (one of the organization's all-projects capabilities, such as "Manage all projects", which apply to every project in their workspace). Absent when no project relationship was involved; events recorded before this field was introduced omit it.

      - `"member"`

      - `"organization_admin"`

      - `"organization_capability"`

      - `"organization_share"`

      - `"owner"`

      - `"unspecified"`

    - `created_at: optional string`

      When this activity occurred.

      format: date-time

    - `memory_version_id: optional string or null`

      The version of the document this change produced, e.g. "memver_...", which links this event to the document's version history; absent in the rare case that no version identifier is available for the change.

    - `organization_id: optional string or null`

      Organization ID this activity is associated with

    - `organization_uuid: optional string or null`

      Organization UUID where the activity occurred. Null when the activity is not tied to an organization (for example, login and logout events or calls to the Compliance API).

  - `ClaudeSecurityKnowledgeDocumentDeleted object`

    A knowledge document was deleted from a Claude Security scan project.

    - `type: optional "claude_security_knowledge_document_deleted"`

      default: claude_security_knowledge_document_deleted

    - `actor: APIActor or UserActor or UnauthenticatedUserActor or 9 more`

      - `APIActor object`

        - `type: optional "api_actor"`

          default: api_actor

        - `api_key_id: string`

        - `ip_address: string`

        - `user_agent: string`

      - `UserActor object`

        - `type: optional "user_actor"`

          default: user_actor

        - `email_address: string`

          format: email

        - `ip_address: string`

        - `user_agent: string`

        - `user_id: string`

      - `UnauthenticatedUserActor object`

        - `type: optional "unauthenticated_user_actor"`

          default: unauthenticated_user_actor

        - `ip_address: string`

        - `user_agent: string`

        - `unauthenticated_email_address: optional string or null`

          format: email

      - `AnthropicActor object`

        - `type: optional "anthropic_actor"`

          default: anthropic_actor

        - `email_address: optional string or null`

          format: email

      - `SystemActor object`

        Automated background processing performed by Anthropic systems, acting
        without a user or customer credential.

        - `type: optional "system_actor"`

          default: system_actor

        - `service: optional string or null`

          Name of the automated process that performed the action, when known.

      - `AgentActor object`

        An agent acting under its own identity rather than a user's.

        - `type: optional "agent_actor"`

          default: agent_actor

        - `agent_id: string`

          The agent's ID, such as "cagt_01HX...".

      - `AdminAPIKeyActor object`

        - `type: optional "admin_api_key_actor"`

          default: admin_api_key_actor

        - `admin_api_key_id: string`

        - `ip_address: string`

        - `user_agent: string`

      - `ServiceAccountActor object`

        - `type: optional "service_account_actor"`

          default: service_account_actor

        - `ip_address: string`

        - `service_account_id: string`

        - `user_agent: string`

      - `ScimDirectorySyncActor object`

        - `type: optional "scim_directory_sync_actor"`

          default: scim_directory_sync_actor

        - `directory_id: string`

        - `workos_event_id: string`

        - `idp_connection_type: optional string or null`

      - `FederatedIdentityActor object`

        A federated external workload authenticated via a verified OIDC token.

        Carries the verified issuer, subject, and audience claims from the
        presented JWT.

        - `type: optional "federated_identity_actor"`

          default: federated_identity_actor

        - `issuer: string`

        - `subject: string`

        - `audience: optional array of string`

        - `ip_address: optional string or null`

        - `user_agent: optional string or null`

      - `FederatedActor object`

        An external identity asserted by a trusted provider — a cloud-provider
        gateway or a customer-registered federation issuer — acting without an
        Anthropic-provisioned account or service account.

        - `type: optional "federated_actor"`

          default: federated_actor

        - `provider: Aws or Azure or Gcp or Oidc`

          - `Aws object`

            Asserting party: the AWS account the organization is bound to.

            - `type: optional "aws"`

              default: aws

            - `account_id: string`

            - `signed_principal: string`

              The AWS-signed ARN of the IAM principal that requested the token.

          - `Azure object`

            Asserting party: the Azure subscription the organization is bound to.

            - `type: optional "azure"`

              default: azure

            - `subscription_id: string`

          - `Gcp object`

            Asserting party: the GCP project the organization is bound to.

            - `type: optional "gcp"`

              default: gcp

            - `project_number: string`

          - `Oidc object`

            Asserting party: a customer-registered OIDC federation issuer.

            - `type: optional "oidc"`

              default: oidc

            - `issuer: optional string or null`

              The federation issuer's URL. Null when the presented credential failed verification.

        - `ip_address: optional string or null`

        - `subject: optional string or null`

          The provider's verified identifier for the caller; its form depends on the provider.

        - `user_agent: optional string or null`

      - `AttestedDeviceActor object`

        An attested mobile device authenticated via Apple App Attest.

        - `type: optional "attested_device_actor"`

          default: attested_device_actor

        - `external_client_id: string`

        - `kid_hash: string`

        - `ip_address: optional string or null`

        - `user_agent: optional string or null`

    - `memory_id: string`

      The memory ID of the knowledge document that was deleted, e.g. "mem_..."; empty when the deletion did not return the document's ID.

    - `scan_project_id: string`

      The scan project the document belonged to, e.g. "spj_...".

    - `workspace_id: string`

      The workspace the scan project belongs to, e.g. "wrkspc_...".

    - `id: optional string`

      Unique identifier for the activity e.g. 'activity_abcd1234'

    - `access_via: optional "member" or "organization_admin" or "organization_capability" or 3 more or null`

      How the actor was authorized to make this change: "owner" (the scan project's owner), "member" (an individually added member), "organization_share" (the project is shared with the actor's organization), "organization_admin" (an administrator of the organization's security scanning), or "organization_capability" (one of the organization's all-projects capabilities, such as "Manage all projects", which apply to every project in their workspace). Absent when no project relationship was involved.

      - `"member"`

      - `"organization_admin"`

      - `"organization_capability"`

      - `"organization_share"`

      - `"owner"`

      - `"unspecified"`

    - `created_at: optional string`

      When this activity occurred.

      format: date-time

    - `organization_id: optional string or null`

      Organization ID this activity is associated with

    - `organization_uuid: optional string or null`

      Organization UUID where the activity occurred. Null when the activity is not tied to an organization (for example, login and logout events or calls to the Compliance API).

    - `previous_memory_version_id: optional string or null`

      The document's current version when it was deleted, e.g. "memver_...", which links this event to the document's version history; absent when it could not be confirmed which version was deleted.

  - `ClaudeSecurityKnowledgeDocumentUpdated object`

    A Claude Security scan project's knowledge document, such as its threat model, was changed.

    - `type: optional "claude_security_knowledge_document_updated"`

      default: claude_security_knowledge_document_updated

    - `actor: APIActor or UserActor or UnauthenticatedUserActor or 9 more`

      - `APIActor object`

        - `type: optional "api_actor"`

          default: api_actor

        - `api_key_id: string`

        - `ip_address: string`

        - `user_agent: string`

      - `UserActor object`

        - `type: optional "user_actor"`

          default: user_actor

        - `email_address: string`

          format: email

        - `ip_address: string`

        - `user_agent: string`

        - `user_id: string`

      - `UnauthenticatedUserActor object`

        - `type: optional "unauthenticated_user_actor"`

          default: unauthenticated_user_actor

        - `ip_address: string`

        - `user_agent: string`

        - `unauthenticated_email_address: optional string or null`

          format: email

      - `AnthropicActor object`

        - `type: optional "anthropic_actor"`

          default: anthropic_actor

        - `email_address: optional string or null`

          format: email

      - `SystemActor object`

        Automated background processing performed by Anthropic systems, acting
        without a user or customer credential.

        - `type: optional "system_actor"`

          default: system_actor

        - `service: optional string or null`

          Name of the automated process that performed the action, when known.

      - `AgentActor object`

        An agent acting under its own identity rather than a user's.

        - `type: optional "agent_actor"`

          default: agent_actor

        - `agent_id: string`

          The agent's ID, such as "cagt_01HX...".

      - `AdminAPIKeyActor object`

        - `type: optional "admin_api_key_actor"`

          default: admin_api_key_actor

        - `admin_api_key_id: string`

        - `ip_address: string`

        - `user_agent: string`

      - `ServiceAccountActor object`

        - `type: optional "service_account_actor"`

          default: service_account_actor

        - `ip_address: string`

        - `service_account_id: string`

        - `user_agent: string`

      - `ScimDirectorySyncActor object`

        - `type: optional "scim_directory_sync_actor"`

          default: scim_directory_sync_actor

        - `directory_id: string`

        - `workos_event_id: string`

        - `idp_connection_type: optional string or null`

      - `FederatedIdentityActor object`

        A federated external workload authenticated via a verified OIDC token.

        Carries the verified issuer, subject, and audience claims from the
        presented JWT.

        - `type: optional "federated_identity_actor"`

          default: federated_identity_actor

        - `issuer: string`

        - `subject: string`

        - `audience: optional array of string`

        - `ip_address: optional string or null`

        - `user_agent: optional string or null`

      - `FederatedActor object`

        An external identity asserted by a trusted provider — a cloud-provider
        gateway or a customer-registered federation issuer — acting without an
        Anthropic-provisioned account or service account.

        - `type: optional "federated_actor"`

          default: federated_actor

        - `provider: Aws or Azure or Gcp or Oidc`

          - `Aws object`

            Asserting party: the AWS account the organization is bound to.

            - `type: optional "aws"`

              default: aws

            - `account_id: string`

            - `signed_principal: string`

              The AWS-signed ARN of the IAM principal that requested the token.

          - `Azure object`

            Asserting party: the Azure subscription the organization is bound to.

            - `type: optional "azure"`

              default: azure

            - `subscription_id: string`

          - `Gcp object`

            Asserting party: the GCP project the organization is bound to.

            - `type: optional "gcp"`

              default: gcp

            - `project_number: string`

          - `Oidc object`

            Asserting party: a customer-registered OIDC federation issuer.

            - `type: optional "oidc"`

              default: oidc

            - `issuer: optional string or null`

              The federation issuer's URL. Null when the presented credential failed verification.

        - `ip_address: optional string or null`

        - `subject: optional string or null`

          The provider's verified identifier for the caller; its form depends on the provider.

        - `user_agent: optional string or null`

      - `AttestedDeviceActor object`

        An attested mobile device authenticated via Apple App Attest.

        - `type: optional "attested_device_actor"`

          default: attested_device_actor

        - `external_client_id: string`

        - `kid_hash: string`

        - `ip_address: optional string or null`

        - `user_agent: optional string or null`

    - `memory_id: string`

      The memory ID of the knowledge document that was changed, e.g. "mem_...".

    - `scan_project_id: string`

      The scan project the document belongs to, e.g. "spj_...".

    - `workspace_id: string`

      The workspace the scan project belongs to, e.g. "wrkspc_...".

    - `id: optional string`

      Unique identifier for the activity e.g. 'activity_abcd1234'

    - `access_via: optional "member" or "organization_admin" or "organization_capability" or 3 more or null`

      How the actor was authorized to make this change: "owner" (the scan project's owner), "member" (an individually added member), "organization_share" (the project is shared with the actor's organization), "organization_admin" (an administrator of the organization's security scanning), or "organization_capability" (one of the organization's all-projects capabilities, such as "Manage all projects", which apply to every project in their workspace). Absent when no project relationship was involved; events recorded before this field was introduced omit it.

      - `"member"`

      - `"organization_admin"`

      - `"organization_capability"`

      - `"organization_share"`

      - `"owner"`

      - `"unspecified"`

    - `created_at: optional string`

      When this activity occurred.

      format: date-time

    - `memory_version_id: optional string or null`

      The version of the document this change produced, e.g. "memver_...", which links this event to the document's version history; absent in the rare case that no version identifier is available for the change.

    - `organization_id: optional string or null`

      Organization ID this activity is associated with

    - `organization_uuid: optional string or null`

      Organization UUID where the activity occurred. Null when the activity is not tied to an organization (for example, login and logout events or calls to the Compliance API).

    - `updated_fields: optional array of string`

      The parts of the document that were changed: "content" (its text), "name". Absent or empty on events that did not record which parts were changed.

  - `ClaudeSecurityKnowledgeDocumentVersionRestored object`

    An earlier version of a Claude Security scan project's knowledge document, such as its threat model, was written back as the document's newest version.

    - `type: optional "claude_security_knowledge_document_version_restored"`

      default: claude_security_knowledge_document_version_restored

    - `actor: APIActor or UserActor or UnauthenticatedUserActor or 9 more`

      - `APIActor object`

        - `type: optional "api_actor"`

          default: api_actor

        - `api_key_id: string`

        - `ip_address: string`

        - `user_agent: string`

      - `UserActor object`

        - `type: optional "user_actor"`

          default: user_actor

        - `email_address: string`

          format: email

        - `ip_address: string`

        - `user_agent: string`

        - `user_id: string`

      - `UnauthenticatedUserActor object`

        - `type: optional "unauthenticated_user_actor"`

          default: unauthenticated_user_actor

        - `ip_address: string`

        - `user_agent: string`

        - `unauthenticated_email_address: optional string or null`

          format: email

      - `AnthropicActor object`

        - `type: optional "anthropic_actor"`

          default: anthropic_actor

        - `email_address: optional string or null`

          format: email

      - `SystemActor object`

        Automated background processing performed by Anthropic systems, acting
        without a user or customer credential.

        - `type: optional "system_actor"`

          default: system_actor

        - `service: optional string or null`

          Name of the automated process that performed the action, when known.

      - `AgentActor object`

        An agent acting under its own identity rather than a user's.

        - `type: optional "agent_actor"`

          default: agent_actor

        - `agent_id: string`

          The agent's ID, such as "cagt_01HX...".

      - `AdminAPIKeyActor object`

        - `type: optional "admin_api_key_actor"`

          default: admin_api_key_actor

        - `admin_api_key_id: string`

        - `ip_address: string`

        - `user_agent: string`

      - `ServiceAccountActor object`

        - `type: optional "service_account_actor"`

          default: service_account_actor

        - `ip_address: string`

        - `service_account_id: string`

        - `user_agent: string`

      - `ScimDirectorySyncActor object`

        - `type: optional "scim_directory_sync_actor"`

          default: scim_directory_sync_actor

        - `directory_id: string`

        - `workos_event_id: string`

        - `idp_connection_type: optional string or null`

      - `FederatedIdentityActor object`

        A federated external workload authenticated via a verified OIDC token.

        Carries the verified issuer, subject, and audience claims from the
        presented JWT.

        - `type: optional "federated_identity_actor"`

          default: federated_identity_actor

        - `issuer: string`

        - `subject: string`

        - `audience: optional array of string`

        - `ip_address: optional string or null`

        - `user_agent: optional string or null`

      - `FederatedActor object`

        An external identity asserted by a trusted provider — a cloud-provider
        gateway or a customer-registered federation issuer — acting without an
        Anthropic-provisioned account or service account.

        - `type: optional "federated_actor"`

          default: federated_actor

        - `provider: Aws or Azure or Gcp or Oidc`

          - `Aws object`

            Asserting party: the AWS account the organization is bound to.

            - `type: optional "aws"`

              default: aws

            - `account_id: string`

            - `signed_principal: string`

              The AWS-signed ARN of the IAM principal that requested the token.

          - `Azure object`

            Asserting party: the Azure subscription the organization is bound to.

            - `type: optional "azure"`

              default: azure

            - `subscription_id: string`

          - `Gcp object`

            Asserting party: the GCP project the organization is bound to.

            - `type: optional "gcp"`

              default: gcp

            - `project_number: string`

          - `Oidc object`

            Asserting party: a customer-registered OIDC federation issuer.

            - `type: optional "oidc"`

              default: oidc

            - `issuer: optional string or null`

              The federation issuer's URL. Null when the presented credential failed verification.

        - `ip_address: optional string or null`

        - `subject: optional string or null`

          The provider's verified identifier for the caller; its form depends on the provider.

        - `user_agent: optional string or null`

      - `AttestedDeviceActor object`

        An attested mobile device authenticated via Apple App Attest.

        - `type: optional "attested_device_actor"`

          default: attested_device_actor

        - `external_client_id: string`

        - `kid_hash: string`

        - `ip_address: optional string or null`

        - `user_agent: optional string or null`

    - `memory_id: string`

      The memory ID of the knowledge document that was restored, e.g. "mem_...".

    - `restored_from_memory_version_id: string`

      The earlier version whose text was written back, e.g. "memver_...".

    - `scan_project_id: string`

      The scan project the document belongs to, e.g. "spj_...".

    - `workspace_id: string`

      The workspace the scan project belongs to, e.g. "wrkspc_...".

    - `id: optional string`

      Unique identifier for the activity e.g. 'activity_abcd1234'

    - `access_via: optional "member" or "organization_admin" or "organization_capability" or 3 more or null`

      How the actor was authorized to make this change: "owner" (the scan project's owner), "member" (an individually added member), "organization_share" (the project is shared with the actor's organization), "organization_admin" (an administrator of the organization's security scanning), or "organization_capability" (one of the organization's all-projects capabilities, such as "Manage all projects", which apply to every project in their workspace). Absent when no project relationship was involved; events recorded before this field was introduced omit it.

      - `"member"`

      - `"organization_admin"`

      - `"organization_capability"`

      - `"organization_share"`

      - `"owner"`

      - `"unspecified"`

    - `created_at: optional string`

      When this activity occurred.

      format: date-time

    - `memory_version_id: optional string or null`

      The new version this restore produced, e.g. "memver_...", which links this event to the document's version history; absent in the rare case that no version identifier is available for the change.

    - `organization_id: optional string or null`

      Organization ID this activity is associated with

    - `organization_uuid: optional string or null`

      Organization UUID where the activity occurred. Null when the activity is not tied to an organization (for example, login and logout events or calls to the Compliance API).

  - `ClaudeSecurityScanProjectAssetAdded object`

    A repository was added to a Claude Security scan project.

    - `type: optional "claude_security_scan_project_asset_added"`

      default: claude_security_scan_project_asset_added

    - `actor: APIActor or UserActor or UnauthenticatedUserActor or 9 more`

      - `APIActor object`

        - `type: optional "api_actor"`

          default: api_actor

        - `api_key_id: string`

        - `ip_address: string`

        - `user_agent: string`

      - `UserActor object`

        - `type: optional "user_actor"`

          default: user_actor

        - `email_address: string`

          format: email

        - `ip_address: string`

        - `user_agent: string`

        - `user_id: string`

      - `UnauthenticatedUserActor object`

        - `type: optional "unauthenticated_user_actor"`

          default: unauthenticated_user_actor

        - `ip_address: string`

        - `user_agent: string`

        - `unauthenticated_email_address: optional string or null`

          format: email

      - `AnthropicActor object`

        - `type: optional "anthropic_actor"`

          default: anthropic_actor

        - `email_address: optional string or null`

          format: email

      - `SystemActor object`

        Automated background processing performed by Anthropic systems, acting
        without a user or customer credential.

        - `type: optional "system_actor"`

          default: system_actor

        - `service: optional string or null`

          Name of the automated process that performed the action, when known.

      - `AgentActor object`

        An agent acting under its own identity rather than a user's.

        - `type: optional "agent_actor"`

          default: agent_actor

        - `agent_id: string`

          The agent's ID, such as "cagt_01HX...".

      - `AdminAPIKeyActor object`

        - `type: optional "admin_api_key_actor"`

          default: admin_api_key_actor

        - `admin_api_key_id: string`

        - `ip_address: string`

        - `user_agent: string`

      - `ServiceAccountActor object`

        - `type: optional "service_account_actor"`

          default: service_account_actor

        - `ip_address: string`

        - `service_account_id: string`

        - `user_agent: string`

      - `ScimDirectorySyncActor object`

        - `type: optional "scim_directory_sync_actor"`

          default: scim_directory_sync_actor

        - `directory_id: string`

        - `workos_event_id: string`

        - `idp_connection_type: optional string or null`

      - `FederatedIdentityActor object`

        A federated external workload authenticated via a verified OIDC token.

        Carries the verified issuer, subject, and audience claims from the
        presented JWT.

        - `type: optional "federated_identity_actor"`

          default: federated_identity_actor

        - `issuer: string`

        - `subject: string`

        - `audience: optional array of string`

        - `ip_address: optional string or null`

        - `user_agent: optional string or null`

      - `FederatedActor object`

        An external identity asserted by a trusted provider — a cloud-provider
        gateway or a customer-registered federation issuer — acting without an
        Anthropic-provisioned account or service account.

        - `type: optional "federated_actor"`

          default: federated_actor

        - `provider: Aws or Azure or Gcp or Oidc`

          - `Aws object`

            Asserting party: the AWS account the organization is bound to.

            - `type: optional "aws"`

              default: aws

            - `account_id: string`

            - `signed_principal: string`

              The AWS-signed ARN of the IAM principal that requested the token.

          - `Azure object`

            Asserting party: the Azure subscription the organization is bound to.

            - `type: optional "azure"`

              default: azure

            - `subscription_id: string`

          - `Gcp object`

            Asserting party: the GCP project the organization is bound to.

            - `type: optional "gcp"`

              default: gcp

            - `project_number: string`

          - `Oidc object`

            Asserting party: a customer-registered OIDC federation issuer.

            - `type: optional "oidc"`

              default: oidc

            - `issuer: optional string or null`

              The federation issuer's URL. Null when the presented credential failed verification.

        - `ip_address: optional string or null`

        - `subject: optional string or null`

          The provider's verified identifier for the caller; its form depends on the provider.

        - `user_agent: optional string or null`

      - `AttestedDeviceActor object`

        An attested mobile device authenticated via Apple App Attest.

        - `type: optional "attested_device_actor"`

          default: attested_device_actor

        - `external_client_id: string`

        - `kid_hash: string`

        - `ip_address: optional string or null`

        - `user_agent: optional string or null`

    - `asset_id: string`

      The asset ID of the repository, e.g. "asst_...".

    - `scan_project_id: string`

      The scan project the repository was added to, e.g. "spj_...".

    - `workspace_id: string`

      The workspace the scan project belongs to, e.g. "wrkspc_...".

    - `id: optional string`

      Unique identifier for the activity e.g. 'activity_abcd1234'

    - `access_via: optional "member" or "organization_admin" or "organization_capability" or 3 more or null`

      How the actor was authorized to make this change: "owner" (the scan project's owner), "member" (an individually added member), "organization_share" (the project is shared with the actor's organization), "organization_admin" (an administrator of the organization's security scanning), or "organization_capability" (one of the organization's all-projects capabilities, such as "Manage all projects", which apply to every project in their workspace). Absent when no project relationship was involved.

      - `"member"`

      - `"organization_admin"`

      - `"organization_capability"`

      - `"organization_share"`

      - `"owner"`

      - `"unspecified"`

    - `created_at: optional string`

      When this activity occurred.

      format: date-time

    - `organization_id: optional string or null`

      Organization ID this activity is associated with

    - `organization_uuid: optional string or null`

      Organization UUID where the activity occurred. Null when the activity is not tied to an organization (for example, login and logout events or calls to the Compliance API).

  - `ClaudeSecurityScanProjectAssetRemoved object`

    A repository was removed from a Claude Security scan project.

    - `type: optional "claude_security_scan_project_asset_removed"`

      default: claude_security_scan_project_asset_removed

    - `actor: APIActor or UserActor or UnauthenticatedUserActor or 9 more`

      - `APIActor object`

        - `type: optional "api_actor"`

          default: api_actor

        - `api_key_id: string`

        - `ip_address: string`

        - `user_agent: string`

      - `UserActor object`

        - `type: optional "user_actor"`

          default: user_actor

        - `email_address: string`

          format: email

        - `ip_address: string`

        - `user_agent: string`

        - `user_id: string`

      - `UnauthenticatedUserActor object`

        - `type: optional "unauthenticated_user_actor"`

          default: unauthenticated_user_actor

        - `ip_address: string`

        - `user_agent: string`

        - `unauthenticated_email_address: optional string or null`

          format: email

      - `AnthropicActor object`

        - `type: optional "anthropic_actor"`

          default: anthropic_actor

        - `email_address: optional string or null`

          format: email

      - `SystemActor object`

        Automated background processing performed by Anthropic systems, acting
        without a user or customer credential.

        - `type: optional "system_actor"`

          default: system_actor

        - `service: optional string or null`

          Name of the automated process that performed the action, when known.

      - `AgentActor object`

        An agent acting under its own identity rather than a user's.

        - `type: optional "agent_actor"`

          default: agent_actor

        - `agent_id: string`

          The agent's ID, such as "cagt_01HX...".

      - `AdminAPIKeyActor object`

        - `type: optional "admin_api_key_actor"`

          default: admin_api_key_actor

        - `admin_api_key_id: string`

        - `ip_address: string`

        - `user_agent: string`

      - `ServiceAccountActor object`

        - `type: optional "service_account_actor"`

          default: service_account_actor

        - `ip_address: string`

        - `service_account_id: string`

        - `user_agent: string`

      - `ScimDirectorySyncActor object`

        - `type: optional "scim_directory_sync_actor"`

          default: scim_directory_sync_actor

        - `directory_id: string`

        - `workos_event_id: string`

        - `idp_connection_type: optional string or null`

      - `FederatedIdentityActor object`

        A federated external workload authenticated via a verified OIDC token.

        Carries the verified issuer, subject, and audience claims from the
        presented JWT.

        - `type: optional "federated_identity_actor"`

          default: federated_identity_actor

        - `issuer: string`

        - `subject: string`

        - `audience: optional array of string`

        - `ip_address: optional string or null`

        - `user_agent: optional string or null`

      - `FederatedActor object`

        An external identity asserted by a trusted provider — a cloud-provider
        gateway or a customer-registered federation issuer — acting without an
        Anthropic-provisioned account or service account.

        - `type: optional "federated_actor"`

          default: federated_actor

        - `provider: Aws or Azure or Gcp or Oidc`

          - `Aws object`

            Asserting party: the AWS account the organization is bound to.

            - `type: optional "aws"`

              default: aws

            - `account_id: string`

            - `signed_principal: string`

              The AWS-signed ARN of the IAM principal that requested the token.

          - `Azure object`

            Asserting party: the Azure subscription the organization is bound to.

            - `type: optional "azure"`

              default: azure

            - `subscription_id: string`

          - `Gcp object`

            Asserting party: the GCP project the organization is bound to.

            - `type: optional "gcp"`

              default: gcp

            - `project_number: string`

          - `Oidc object`

            Asserting party: a customer-registered OIDC federation issuer.

            - `type: optional "oidc"`

              default: oidc

            - `issuer: optional string or null`

              The federation issuer's URL. Null when the presented credential failed verification.

        - `ip_address: optional string or null`

        - `subject: optional string or null`

          The provider's verified identifier for the caller; its form depends on the provider.

        - `user_agent: optional string or null`

      - `AttestedDeviceActor object`

        An attested mobile device authenticated via Apple App Attest.

        - `type: optional "attested_device_actor"`

          default: attested_device_actor

        - `external_client_id: string`

        - `kid_hash: string`

        - `ip_address: optional string or null`

        - `user_agent: optional string or null`

    - `asset_id: string`

      The asset ID of the repository, e.g. "asst_...".

    - `scan_project_id: string`

      The scan project the repository was removed from, e.g. "spj_...".

    - `workspace_id: string`

      The workspace the scan project belongs to, e.g. "wrkspc_...".

    - `id: optional string`

      Unique identifier for the activity e.g. 'activity_abcd1234'

    - `access_via: optional "member" or "organization_admin" or "organization_capability" or 3 more or null`

      How the actor was authorized to make this change: "owner" (the scan project's owner), "member" (an individually added member), "organization_share" (the project is shared with the actor's organization), "organization_admin" (an administrator of the organization's security scanning), or "organization_capability" (one of the organization's all-projects capabilities, such as "Manage all projects", which apply to every project in their workspace). Absent when no project relationship was involved.

      - `"member"`

      - `"organization_admin"`

      - `"organization_capability"`

      - `"organization_share"`

      - `"owner"`

      - `"unspecified"`

    - `created_at: optional string`

      When this activity occurred.

      format: date-time

    - `organization_id: optional string or null`

      Organization ID this activity is associated with

    - `organization_uuid: optional string or null`

      Organization UUID where the activity occurred. Null when the activity is not tied to an organization (for example, login and logout events or calls to the Compliance API).

  - `ClaudeSecurityScanProjectAssetUpdated object`

    A repository's scan settings, such as its branch or directories, were changed in a Claude Security scan project.

    - `type: optional "claude_security_scan_project_asset_updated"`

      default: claude_security_scan_project_asset_updated

    - `actor: APIActor or UserActor or UnauthenticatedUserActor or 9 more`

      - `APIActor object`

        - `type: optional "api_actor"`

          default: api_actor

        - `api_key_id: string`

        - `ip_address: string`

        - `user_agent: string`

      - `UserActor object`

        - `type: optional "user_actor"`

          default: user_actor

        - `email_address: string`

          format: email

        - `ip_address: string`

        - `user_agent: string`

        - `user_id: string`

      - `UnauthenticatedUserActor object`

        - `type: optional "unauthenticated_user_actor"`

          default: unauthenticated_user_actor

        - `ip_address: string`

        - `user_agent: string`

        - `unauthenticated_email_address: optional string or null`

          format: email

      - `AnthropicActor object`

        - `type: optional "anthropic_actor"`

          default: anthropic_actor

        - `email_address: optional string or null`

          format: email

      - `SystemActor object`

        Automated background processing performed by Anthropic systems, acting
        without a user or customer credential.

        - `type: optional "system_actor"`

          default: system_actor

        - `service: optional string or null`

          Name of the automated process that performed the action, when known.

      - `AgentActor object`

        An agent acting under its own identity rather than a user's.

        - `type: optional "agent_actor"`

          default: agent_actor

        - `agent_id: string`

          The agent's ID, such as "cagt_01HX...".

      - `AdminAPIKeyActor object`

        - `type: optional "admin_api_key_actor"`

          default: admin_api_key_actor

        - `admin_api_key_id: string`

        - `ip_address: string`

        - `user_agent: string`

      - `ServiceAccountActor object`

        - `type: optional "service_account_actor"`

          default: service_account_actor

        - `ip_address: string`

        - `service_account_id: string`

        - `user_agent: string`

      - `ScimDirectorySyncActor object`

        - `type: optional "scim_directory_sync_actor"`

          default: scim_directory_sync_actor

        - `directory_id: string`

        - `workos_event_id: string`

        - `idp_connection_type: optional string or null`

      - `FederatedIdentityActor object`

        A federated external workload authenticated via a verified OIDC token.

        Carries the verified issuer, subject, and audience claims from the
        presented JWT.

        - `type: optional "federated_identity_actor"`

          default: federated_identity_actor

        - `issuer: string`

        - `subject: string`

        - `audience: optional array of string`

        - `ip_address: optional string or null`

        - `user_agent: optional string or null`

      - `FederatedActor object`

        An external identity asserted by a trusted provider — a cloud-provider
        gateway or a customer-registered federation issuer — acting without an
        Anthropic-provisioned account or service account.

        - `type: optional "federated_actor"`

          default: federated_actor

        - `provider: Aws or Azure or Gcp or Oidc`

          - `Aws object`

            Asserting party: the AWS account the organization is bound to.

            - `type: optional "aws"`

              default: aws

            - `account_id: string`

            - `signed_principal: string`

              The AWS-signed ARN of the IAM principal that requested the token.

          - `Azure object`

            Asserting party: the Azure subscription the organization is bound to.

            - `type: optional "azure"`

              default: azure

            - `subscription_id: string`

          - `Gcp object`

            Asserting party: the GCP project the organization is bound to.

            - `type: optional "gcp"`

              default: gcp

            - `project_number: string`

          - `Oidc object`

            Asserting party: a customer-registered OIDC federation issuer.

            - `type: optional "oidc"`

              default: oidc

            - `issuer: optional string or null`

              The federation issuer's URL. Null when the presented credential failed verification.

        - `ip_address: optional string or null`

        - `subject: optional string or null`

          The provider's verified identifier for the caller; its form depends on the provider.

        - `user_agent: optional string or null`

      - `AttestedDeviceActor object`

        An attested mobile device authenticated via Apple App Attest.

        - `type: optional "attested_device_actor"`

          default: attested_device_actor

        - `external_client_id: string`

        - `kid_hash: string`

        - `ip_address: optional string or null`

        - `user_agent: optional string or null`

    - `asset_id: string`

      The asset ID of the repository, e.g. "asst_...".

    - `scan_project_id: string`

      The scan project the repository belongs to, e.g. "spj_...".

    - `workspace_id: string`

      The workspace the scan project belongs to, e.g. "wrkspc_...".

    - `id: optional string`

      Unique identifier for the activity e.g. 'activity_abcd1234'

    - `access_via: optional "member" or "organization_admin" or "organization_capability" or 3 more or null`

      How the actor was authorized to make this change: "owner" (the scan project's owner), "member" (an individually added member), "organization_share" (the project is shared with the actor's organization), "organization_admin" (an administrator of the organization's security scanning), or "organization_capability" (one of the organization's all-projects capabilities, such as "Manage all projects", which apply to every project in their workspace). Absent when no project relationship was involved.

      - `"member"`

      - `"organization_admin"`

      - `"organization_capability"`

      - `"organization_share"`

      - `"owner"`

      - `"unspecified"`

    - `created_at: optional string`

      When this activity occurred.

      format: date-time

    - `organization_id: optional string or null`

      Organization ID this activity is associated with

    - `organization_uuid: optional string or null`

      Organization UUID where the activity occurred. Null when the activity is not tied to an organization (for example, login and logout events or calls to the Compliance API).

    - `updated_fields: optional array of string`

      The settings whose value changed, e.g. "branch", "base_paths" (directories that are scanned) or "exclude_paths" (directories left out). The list can be empty.

  - `ClaudeSecurityScanProjectOwnershipTransferred object`

    Ownership of a Claude Security scan project was transferred to a member of the organization.

    - `type: optional "claude_security_scan_project_ownership_transferred"`

      default: claude_security_scan_project_ownership_transferred

    - `actor: APIActor or UserActor or UnauthenticatedUserActor or 9 more`

      - `APIActor object`

        - `type: optional "api_actor"`

          default: api_actor

        - `api_key_id: string`

        - `ip_address: string`

        - `user_agent: string`

      - `UserActor object`

        - `type: optional "user_actor"`

          default: user_actor

        - `email_address: string`

          format: email

        - `ip_address: string`

        - `user_agent: string`

        - `user_id: string`

      - `UnauthenticatedUserActor object`

        - `type: optional "unauthenticated_user_actor"`

          default: unauthenticated_user_actor

        - `ip_address: string`

        - `user_agent: string`

        - `unauthenticated_email_address: optional string or null`

          format: email

      - `AnthropicActor object`

        - `type: optional "anthropic_actor"`

          default: anthropic_actor

        - `email_address: optional string or null`

          format: email

      - `SystemActor object`

        Automated background processing performed by Anthropic systems, acting
        without a user or customer credential.

        - `type: optional "system_actor"`

          default: system_actor

        - `service: optional string or null`

          Name of the automated process that performed the action, when known.

      - `AgentActor object`

        An agent acting under its own identity rather than a user's.

        - `type: optional "agent_actor"`

          default: agent_actor

        - `agent_id: string`

          The agent's ID, such as "cagt_01HX...".

      - `AdminAPIKeyActor object`

        - `type: optional "admin_api_key_actor"`

          default: admin_api_key_actor

        - `admin_api_key_id: string`

        - `ip_address: string`

        - `user_agent: string`

      - `ServiceAccountActor object`

        - `type: optional "service_account_actor"`

          default: service_account_actor

        - `ip_address: string`

        - `service_account_id: string`

        - `user_agent: string`

      - `ScimDirectorySyncActor object`

        - `type: optional "scim_directory_sync_actor"`

          default: scim_directory_sync_actor

        - `directory_id: string`

        - `workos_event_id: string`

        - `idp_connection_type: optional string or null`

      - `FederatedIdentityActor object`

        A federated external workload authenticated via a verified OIDC token.

        Carries the verified issuer, subject, and audience claims from the
        presented JWT.

        - `type: optional "federated_identity_actor"`

          default: federated_identity_actor

        - `issuer: string`

        - `subject: string`

        - `audience: optional array of string`

        - `ip_address: optional string or null`

        - `user_agent: optional string or null`

      - `FederatedActor object`

        An external identity asserted by a trusted provider — a cloud-provider
        gateway or a customer-registered federation issuer — acting without an
        Anthropic-provisioned account or service account.

        - `type: optional "federated_actor"`

          default: federated_actor

        - `provider: Aws or Azure or Gcp or Oidc`

          - `Aws object`

            Asserting party: the AWS account the organization is bound to.

            - `type: optional "aws"`

              default: aws

            - `account_id: string`

            - `signed_principal: string`

              The AWS-signed ARN of the IAM principal that requested the token.

          - `Azure object`

            Asserting party: the Azure subscription the organization is bound to.

            - `type: optional "azure"`

              default: azure

            - `subscription_id: string`

          - `Gcp object`

            Asserting party: the GCP project the organization is bound to.

            - `type: optional "gcp"`

              default: gcp

            - `project_number: string`

          - `Oidc object`

            Asserting party: a customer-registered OIDC federation issuer.

            - `type: optional "oidc"`

              default: oidc

            - `issuer: optional string or null`

              The federation issuer's URL. Null when the presented credential failed verification.

        - `ip_address: optional string or null`

        - `subject: optional string or null`

          The provider's verified identifier for the caller; its form depends on the provider.

        - `user_agent: optional string or null`

      - `AttestedDeviceActor object`

        An attested mobile device authenticated via Apple App Attest.

        - `type: optional "attested_device_actor"`

          default: attested_device_actor

        - `external_client_id: string`

        - `kid_hash: string`

        - `ip_address: optional string or null`

        - `user_agent: optional string or null`

    - `new_owner_id: string`

      The person who became the scan project's owner, e.g. "user_...".

    - `scan_project_id: string`

      The scan project whose ownership was transferred, e.g. "spj_...".

    - `workspace_id: string`

      The workspace the scan project belongs to, e.g. "wrkspc_...".

    - `id: optional string`

      Unique identifier for the activity e.g. 'activity_abcd1234'

    - `access_via: optional "organization_admin" or "organization_capability" or "owner" or "unspecified" or null`

      How the actor was authorized to make this change: "owner" (the scan project's owner before the transfer), "organization_admin" (an administrator of the organization's security scanning), or "organization_capability" (one of the organization's all-projects capabilities, such as "Manage all projects", which apply to every project in their workspace); absent when no project relationship was involved.

      - `"organization_admin"`

      - `"organization_capability"`

      - `"owner"`

      - `"unspecified"`

    - `created_at: optional string`

      When this activity occurred.

      format: date-time

    - `organization_id: optional string or null`

      Organization ID this activity is associated with

    - `organization_uuid: optional string or null`

      Organization UUID where the activity occurred. Null when the activity is not tied to an organization (for example, login and logout events or calls to the Compliance API).

    - `previous_owner_id: optional string or null`

      The person who owned the scan project before the transfer, e.g. "user_..."; absent when the scan project had no owner before the transfer.

  - `ClaudeSkillAutoDisabled object`

    A skill that had been turned on for a member automatically was turned off for them automatically, not by the member; reason says why.

    - `type: optional "claude_skill_auto_disabled"`

      default: claude_skill_auto_disabled

    - `actor: APIActor or UserActor or UnauthenticatedUserActor or 9 more`

      - `APIActor object`

        - `type: optional "api_actor"`

          default: api_actor

        - `api_key_id: string`

        - `ip_address: string`

        - `user_agent: string`

      - `UserActor object`

        - `type: optional "user_actor"`

          default: user_actor

        - `email_address: string`

          format: email

        - `ip_address: string`

        - `user_agent: string`

        - `user_id: string`

      - `UnauthenticatedUserActor object`

        - `type: optional "unauthenticated_user_actor"`

          default: unauthenticated_user_actor

        - `ip_address: string`

        - `user_agent: string`

        - `unauthenticated_email_address: optional string or null`

          format: email

      - `AnthropicActor object`

        - `type: optional "anthropic_actor"`

          default: anthropic_actor

        - `email_address: optional string or null`

          format: email

      - `SystemActor object`

        Automated background processing performed by Anthropic systems, acting
        without a user or customer credential.

        - `type: optional "system_actor"`

          default: system_actor

        - `service: optional string or null`

          Name of the automated process that performed the action, when known.

      - `AgentActor object`

        An agent acting under its own identity rather than a user's.

        - `type: optional "agent_actor"`

          default: agent_actor

        - `agent_id: string`

          The agent's ID, such as "cagt_01HX...".

      - `AdminAPIKeyActor object`

        - `type: optional "admin_api_key_actor"`

          default: admin_api_key_actor

        - `admin_api_key_id: string`

        - `ip_address: string`

        - `user_agent: string`

      - `ServiceAccountActor object`

        - `type: optional "service_account_actor"`

          default: service_account_actor

        - `ip_address: string`

        - `service_account_id: string`

        - `user_agent: string`

      - `ScimDirectorySyncActor object`

        - `type: optional "scim_directory_sync_actor"`

          default: scim_directory_sync_actor

        - `directory_id: string`

        - `workos_event_id: string`

        - `idp_connection_type: optional string or null`

      - `FederatedIdentityActor object`

        A federated external workload authenticated via a verified OIDC token.

        Carries the verified issuer, subject, and audience claims from the
        presented JWT.

        - `type: optional "federated_identity_actor"`

          default: federated_identity_actor

        - `issuer: string`

        - `subject: string`

        - `audience: optional array of string`

        - `ip_address: optional string or null`

        - `user_agent: optional string or null`

      - `FederatedActor object`

        An external identity asserted by a trusted provider — a cloud-provider
        gateway or a customer-registered federation issuer — acting without an
        Anthropic-provisioned account or service account.

        - `type: optional "federated_actor"`

          default: federated_actor

        - `provider: Aws or Azure or Gcp or Oidc`

          - `Aws object`

            Asserting party: the AWS account the organization is bound to.

            - `type: optional "aws"`

              default: aws

            - `account_id: string`

            - `signed_principal: string`

              The AWS-signed ARN of the IAM principal that requested the token.

          - `Azure object`

            Asserting party: the Azure subscription the organization is bound to.

            - `type: optional "azure"`

              default: azure

            - `subscription_id: string`

          - `Gcp object`

            Asserting party: the GCP project the organization is bound to.

            - `type: optional "gcp"`

              default: gcp

            - `project_number: string`

          - `Oidc object`

            Asserting party: a customer-registered OIDC federation issuer.

            - `type: optional "oidc"`

              default: oidc

            - `issuer: optional string or null`

              The federation issuer's URL. Null when the presented credential failed verification.

        - `ip_address: optional string or null`

        - `subject: optional string or null`

          The provider's verified identifier for the caller; its form depends on the provider.

        - `user_agent: optional string or null`

      - `AttestedDeviceActor object`

        An attested mobile device authenticated via Apple App Attest.

        - `type: optional "attested_device_actor"`

          default: attested_device_actor

        - `external_client_id: string`

        - `kid_hash: string`

        - `ip_address: optional string or null`

        - `user_agent: optional string or null`

    - `reason: "auto_enable_reverted" or "content_changed" or "unspecified"`

      Why the skill was turned off automatically: "content_changed" (a change to the skill was saved or attempted, or the skill was scanned again, and it could not be confirmed as still eligible to be on automatically) or "auto_enable_reverted" (Anthropic turned off skills that had been turned on automatically; not in response to a change to this skill).

      - `"auto_enable_reverted"`

      - `"content_changed"`

      - `"unspecified"`

    - `user_id: string`

      The member the skill was turned off for.

    - `id: optional string`

      Unique identifier for the activity e.g. 'activity_abcd1234'

    - `created_at: optional string`

      When this activity occurred.

      format: date-time

    - `organization_id: optional string or null`

      Organization ID this activity is associated with

    - `organization_uuid: optional string or null`

      Organization UUID where the activity occurred. Null when the activity is not tied to an organization (for example, login and logout events or calls to the Compliance API).

    - `shared_by_user_id: optional string or null`

      For a skill that had been turned on because it was shared: the member who shared it.

    - `skill_id: optional string or null`

      The skill that was turned off.

    - `skill_name: optional string or null`

      The name of the skill that was turned off.

    - `skill_version: optional string or null`

      The version of the skill the member had just before it was turned off. Absent when not known.

  - `ClaudeSkillAutoEnabled object`

    A skill was turned on for a member automatically, not by the member; trigger gives the cause, such as another member sharing an eligible skill with them.

    - `type: optional "claude_skill_auto_enabled"`

      default: claude_skill_auto_enabled

    - `actor: APIActor or UserActor or UnauthenticatedUserActor or 9 more`

      - `APIActor object`

        - `type: optional "api_actor"`

          default: api_actor

        - `api_key_id: string`

        - `ip_address: string`

        - `user_agent: string`

      - `UserActor object`

        - `type: optional "user_actor"`

          default: user_actor

        - `email_address: string`

          format: email

        - `ip_address: string`

        - `user_agent: string`

        - `user_id: string`

      - `UnauthenticatedUserActor object`

        - `type: optional "unauthenticated_user_actor"`

          default: unauthenticated_user_actor

        - `ip_address: string`

        - `user_agent: string`

        - `unauthenticated_email_address: optional string or null`

          format: email

      - `AnthropicActor object`

        - `type: optional "anthropic_actor"`

          default: anthropic_actor

        - `email_address: optional string or null`

          format: email

      - `SystemActor object`

        Automated background processing performed by Anthropic systems, acting
        without a user or customer credential.

        - `type: optional "system_actor"`

          default: system_actor

        - `service: optional string or null`

          Name of the automated process that performed the action, when known.

      - `AgentActor object`

        An agent acting under its own identity rather than a user's.

        - `type: optional "agent_actor"`

          default: agent_actor

        - `agent_id: string`

          The agent's ID, such as "cagt_01HX...".

      - `AdminAPIKeyActor object`

        - `type: optional "admin_api_key_actor"`

          default: admin_api_key_actor

        - `admin_api_key_id: string`

        - `ip_address: string`

        - `user_agent: string`

      - `ServiceAccountActor object`

        - `type: optional "service_account_actor"`

          default: service_account_actor

        - `ip_address: string`

        - `service_account_id: string`

        - `user_agent: string`

      - `ScimDirectorySyncActor object`

        - `type: optional "scim_directory_sync_actor"`

          default: scim_directory_sync_actor

        - `directory_id: string`

        - `workos_event_id: string`

        - `idp_connection_type: optional string or null`

      - `FederatedIdentityActor object`

        A federated external workload authenticated via a verified OIDC token.

        Carries the verified issuer, subject, and audience claims from the
        presented JWT.

        - `type: optional "federated_identity_actor"`

          default: federated_identity_actor

        - `issuer: string`

        - `subject: string`

        - `audience: optional array of string`

        - `ip_address: optional string or null`

        - `user_agent: optional string or null`

      - `FederatedActor object`

        An external identity asserted by a trusted provider — a cloud-provider
        gateway or a customer-registered federation issuer — acting without an
        Anthropic-provisioned account or service account.

        - `type: optional "federated_actor"`

          default: federated_actor

        - `provider: Aws or Azure or Gcp or Oidc`

          - `Aws object`

            Asserting party: the AWS account the organization is bound to.

            - `type: optional "aws"`

              default: aws

            - `account_id: string`

            - `signed_principal: string`

              The AWS-signed ARN of the IAM principal that requested the token.

          - `Azure object`

            Asserting party: the Azure subscription the organization is bound to.

            - `type: optional "azure"`

              default: azure

            - `subscription_id: string`

          - `Gcp object`

            Asserting party: the GCP project the organization is bound to.

            - `type: optional "gcp"`

              default: gcp

            - `project_number: string`

          - `Oidc object`

            Asserting party: a customer-registered OIDC federation issuer.

            - `type: optional "oidc"`

              default: oidc

            - `issuer: optional string or null`

              The federation issuer's URL. Null when the presented credential failed verification.

        - `ip_address: optional string or null`

        - `subject: optional string or null`

          The provider's verified identifier for the caller; its form depends on the provider.

        - `user_agent: optional string or null`

      - `AttestedDeviceActor object`

        An attested mobile device authenticated via Apple App Attest.

        - `type: optional "attested_device_actor"`

          default: attested_device_actor

        - `external_client_id: string`

        - `kid_hash: string`

        - `ip_address: optional string or null`

        - `user_agent: optional string or null`

    - `trigger: "share" or "unspecified"`

      What caused the skill to be turned on automatically: "share" (another member shared it with the member, directly or through a group).

      - `"share"`

      - `"unspecified"`

    - `user_id: string`

      The member the skill was turned on for.

    - `id: optional string`

      Unique identifier for the activity e.g. 'activity_abcd1234'

    - `created_at: optional string`

      When this activity occurred.

      format: date-time

    - `organization_id: optional string or null`

      Organization ID this activity is associated with

    - `organization_uuid: optional string or null`

      Organization UUID where the activity occurred. Null when the activity is not tied to an organization (for example, login and logout events or calls to the Compliance API).

    - `shared_at: optional string or null`

      For a skill turned on because it was shared: when it was shared with the member or with their group.

      format: date-time

    - `shared_by_user_id: optional string or null`

      For a skill turned on because it was shared: the member who shared it.

    - `shared_via: optional "direct" or "group" or "unspecified" or null`

      For a skill turned on because it was shared: "direct" if shared with the member themselves, "group" if shared with a group they belong to.

      - `"direct"`

      - `"group"`

      - `"unspecified"`

    - `skill_id: optional string or null`

      The skill that was turned on.

    - `skill_name: optional string or null`

      The name of the skill that was turned on.

    - `skill_version: optional string or null`

      The version of the skill that was turned on.

  - `ClaudeSkillDownloaded object`

    A member explicitly downloaded a skill's files to their device: the Download action in Claude, a single file saved from the skill viewer, or an install they asked one of their Claude apps for. Background syncs to the Claude apps, viewing a skill in the app and services reading a skill on the member's behalf are not recorded.

    - `type: optional "claude_skill_downloaded"`

      default: claude_skill_downloaded

    - `actor: APIActor or UserActor or UnauthenticatedUserActor or 9 more`

      - `APIActor object`

        - `type: optional "api_actor"`

          default: api_actor

        - `api_key_id: string`

        - `ip_address: string`

        - `user_agent: string`

      - `UserActor object`

        - `type: optional "user_actor"`

          default: user_actor

        - `email_address: string`

          format: email

        - `ip_address: string`

        - `user_agent: string`

        - `user_id: string`

      - `UnauthenticatedUserActor object`

        - `type: optional "unauthenticated_user_actor"`

          default: unauthenticated_user_actor

        - `ip_address: string`

        - `user_agent: string`

        - `unauthenticated_email_address: optional string or null`

          format: email

      - `AnthropicActor object`

        - `type: optional "anthropic_actor"`

          default: anthropic_actor

        - `email_address: optional string or null`

          format: email

      - `SystemActor object`

        Automated background processing performed by Anthropic systems, acting
        without a user or customer credential.

        - `type: optional "system_actor"`

          default: system_actor

        - `service: optional string or null`

          Name of the automated process that performed the action, when known.

      - `AgentActor object`

        An agent acting under its own identity rather than a user's.

        - `type: optional "agent_actor"`

          default: agent_actor

        - `agent_id: string`

          The agent's ID, such as "cagt_01HX...".

      - `AdminAPIKeyActor object`

        - `type: optional "admin_api_key_actor"`

          default: admin_api_key_actor

        - `admin_api_key_id: string`

        - `ip_address: string`

        - `user_agent: string`

      - `ServiceAccountActor object`

        - `type: optional "service_account_actor"`

          default: service_account_actor

        - `ip_address: string`

        - `service_account_id: string`

        - `user_agent: string`

      - `ScimDirectorySyncActor object`

        - `type: optional "scim_directory_sync_actor"`

          default: scim_directory_sync_actor

        - `directory_id: string`

        - `workos_event_id: string`

        - `idp_connection_type: optional string or null`

      - `FederatedIdentityActor object`

        A federated external workload authenticated via a verified OIDC token.

        Carries the verified issuer, subject, and audience claims from the
        presented JWT.

        - `type: optional "federated_identity_actor"`

          default: federated_identity_actor

        - `issuer: string`

        - `subject: string`

        - `audience: optional array of string`

        - `ip_address: optional string or null`

        - `user_agent: optional string or null`

      - `FederatedActor object`

        An external identity asserted by a trusted provider — a cloud-provider
        gateway or a customer-registered federation issuer — acting without an
        Anthropic-provisioned account or service account.

        - `type: optional "federated_actor"`

          default: federated_actor

        - `provider: Aws or Azure or Gcp or Oidc`

          - `Aws object`

            Asserting party: the AWS account the organization is bound to.

            - `type: optional "aws"`

              default: aws

            - `account_id: string`

            - `signed_principal: string`

              The AWS-signed ARN of the IAM principal that requested the token.

          - `Azure object`

            Asserting party: the Azure subscription the organization is bound to.

            - `type: optional "azure"`

              default: azure

            - `subscription_id: string`

          - `Gcp object`

            Asserting party: the GCP project the organization is bound to.

            - `type: optional "gcp"`

              default: gcp

            - `project_number: string`

          - `Oidc object`

            Asserting party: a customer-registered OIDC federation issuer.

            - `type: optional "oidc"`

              default: oidc

            - `issuer: optional string or null`

              The federation issuer's URL. Null when the presented credential failed verification.

        - `ip_address: optional string or null`

        - `subject: optional string or null`

          The provider's verified identifier for the caller; its form depends on the provider.

        - `user_agent: optional string or null`

      - `AttestedDeviceActor object`

        An attested mobile device authenticated via Apple App Attest.

        - `type: optional "attested_device_actor"`

          default: attested_device_actor

        - `external_client_id: string`

        - `kid_hash: string`

        - `ip_address: optional string or null`

        - `user_agent: optional string or null`

    - `download_kind: "bundle" or "file" or "instructions" or "unspecified"`

      Whether the whole bundle, one file, or only the instructions were downloaded.

      - `"bundle"`

      - `"file"`

      - `"instructions"`

      - `"unspecified"`

    - `skill_id: string`

      The skill that was downloaded.

    - `id: optional string`

      Unique identifier for the activity e.g. 'activity_abcd1234'

    - `created_at: optional string`

      When this activity occurred.

      format: date-time

    - `marketplace_id: optional string or null`

      The marketplace of the plugin that carries the skill, if any.

    - `organization_id: optional string or null`

      Organization ID this activity is associated with

    - `organization_uuid: optional string or null`

      Organization UUID where the activity occurred. Null when the activity is not tied to an organization (for example, login and logout events or calls to the Compliance API).

    - `owner_user_id: optional string or null`

      The member who owns the skill; unset for an organization-owned skill.

    - `plugin_id: optional string or null`

      The plugin that carries the skill, if any.

    - `scope: optional "organization" or "personal" or "unspecified" or null`

      Whether the skill is a member's own or the organization's.

      - `"organization"`

      - `"personal"`

      - `"unspecified"`

    - `skill_name: optional string or null`

      The name of the skill that was downloaded.

    - `skill_version: optional string or null`

      The version that was downloaded; unset for an unversioned skill.

  - `ClaudeSkillSecurityScanOverrideUpdated object`

    An administrator allowed a skill version despite its security scan's verdict, or that allowance was revoked.

    For a skill that works as a plugin,
    claude_plugin_security_scan_override_updated is recorded instead.

    - `type: optional "claude_skill_security_scan_override_updated"`

      default: claude_skill_security_scan_override_updated

    - `action: "allowed" or "revoked" or "unspecified"`

      Whether the allowance was recorded or revoked.

      - `"allowed"`

      - `"revoked"`

      - `"unspecified"`

    - `actor: APIActor or UserActor or UnauthenticatedUserActor or 9 more`

      - `APIActor object`

        - `type: optional "api_actor"`

          default: api_actor

        - `api_key_id: string`

        - `ip_address: string`

        - `user_agent: string`

      - `UserActor object`

        - `type: optional "user_actor"`

          default: user_actor

        - `email_address: string`

          format: email

        - `ip_address: string`

        - `user_agent: string`

        - `user_id: string`

      - `UnauthenticatedUserActor object`

        - `type: optional "unauthenticated_user_actor"`

          default: unauthenticated_user_actor

        - `ip_address: string`

        - `user_agent: string`

        - `unauthenticated_email_address: optional string or null`

          format: email

      - `AnthropicActor object`

        - `type: optional "anthropic_actor"`

          default: anthropic_actor

        - `email_address: optional string or null`

          format: email

      - `SystemActor object`

        Automated background processing performed by Anthropic systems, acting
        without a user or customer credential.

        - `type: optional "system_actor"`

          default: system_actor

        - `service: optional string or null`

          Name of the automated process that performed the action, when known.

      - `AgentActor object`

        An agent acting under its own identity rather than a user's.

        - `type: optional "agent_actor"`

          default: agent_actor

        - `agent_id: string`

          The agent's ID, such as "cagt_01HX...".

      - `AdminAPIKeyActor object`

        - `type: optional "admin_api_key_actor"`

          default: admin_api_key_actor

        - `admin_api_key_id: string`

        - `ip_address: string`

        - `user_agent: string`

      - `ServiceAccountActor object`

        - `type: optional "service_account_actor"`

          default: service_account_actor

        - `ip_address: string`

        - `service_account_id: string`

        - `user_agent: string`

      - `ScimDirectorySyncActor object`

        - `type: optional "scim_directory_sync_actor"`

          default: scim_directory_sync_actor

        - `directory_id: string`

        - `workos_event_id: string`

        - `idp_connection_type: optional string or null`

      - `FederatedIdentityActor object`

        A federated external workload authenticated via a verified OIDC token.

        Carries the verified issuer, subject, and audience claims from the
        presented JWT.

        - `type: optional "federated_identity_actor"`

          default: federated_identity_actor

        - `issuer: string`

        - `subject: string`

        - `audience: optional array of string`

        - `ip_address: optional string or null`

        - `user_agent: optional string or null`

      - `FederatedActor object`

        An external identity asserted by a trusted provider — a cloud-provider
        gateway or a customer-registered federation issuer — acting without an
        Anthropic-provisioned account or service account.

        - `type: optional "federated_actor"`

          default: federated_actor

        - `provider: Aws or Azure or Gcp or Oidc`

          - `Aws object`

            Asserting party: the AWS account the organization is bound to.

            - `type: optional "aws"`

              default: aws

            - `account_id: string`

            - `signed_principal: string`

              The AWS-signed ARN of the IAM principal that requested the token.

          - `Azure object`

            Asserting party: the Azure subscription the organization is bound to.

            - `type: optional "azure"`

              default: azure

            - `subscription_id: string`

          - `Gcp object`

            Asserting party: the GCP project the organization is bound to.

            - `type: optional "gcp"`

              default: gcp

            - `project_number: string`

          - `Oidc object`

            Asserting party: a customer-registered OIDC federation issuer.

            - `type: optional "oidc"`

              default: oidc

            - `issuer: optional string or null`

              The federation issuer's URL. Null when the presented credential failed verification.

        - `ip_address: optional string or null`

        - `subject: optional string or null`

          The provider's verified identifier for the caller; its form depends on the provider.

        - `user_agent: optional string or null`

      - `AttestedDeviceActor object`

        An attested mobile device authenticated via Apple App Attest.

        - `type: optional "attested_device_actor"`

          default: attested_device_actor

        - `external_client_id: string`

        - `kid_hash: string`

        - `ip_address: optional string or null`

        - `user_agent: optional string or null`

    - `revocation_reason: "admin" or "superseded" or "unspecified"`

      Why the allowance was revoked: admin when an administrator revoked it; superseded when the system revoked it because a newer completed scan replaced the allowed one or the allowed scan was no longer on record; unspecified when the allowance was recorded. The system records a superseded revocation only when an administrator next allows or revokes on the version, so the event can come long after the allowance stopped applying, or not at all.

      - `"admin"`

      - `"superseded"`

      - `"unspecified"`

    - `scan_id: string`

      Identifier of the security scan whose verdict the decision applies to.

    - `skill_version: string`

      Version of the skill the decision applies to, as the security scan reported it.

    - `id: optional string`

      Unique identifier for the activity e.g. 'activity_abcd1234'

    - `allowed_at: optional string or null`

      When the allowance was recorded (on a revocation, when the revoked allowance had been recorded).

      format: date-time

    - `allowed_by_user_id: optional string or null`

      On a revocation, the administrator who had recorded the allowance; null on an allow, where the event's actor is the administrator who allowed it.

    - `created_at: optional string`

      When this activity occurred.

      format: date-time

    - `organization_id: optional string or null`

      Organization ID this activity is associated with

    - `organization_uuid: optional string or null`

      Organization UUID where the activity occurred. Null when the activity is not tied to an organization (for example, login and logout events or calls to the Compliance API).

    - `scan: optional object or null`

      A snapshot of the security scan in effect for the version at that moment; null when the version had no scan or the scan's result could not be read.

      - `assessment: "fail" or "pass" or "unknown" or 2 more`

        The Anthropic security scan's own verdict.

        - `"fail"`

        - `"pass"`

        - `"unknown"`

        - `"unspecified"`

        - `"warn"`

      - `combined_assessment: "fail" or "pass" or "unknown" or 2 more`

        The scan's overall verdict; never less strict than assessment. From least to most strict: pass, warn, unknown, fail.

        - `"fail"`

        - `"pass"`

        - `"unknown"`

        - `"unspecified"`

        - `"warn"`

      - `scan_id: string`

        Identifier of the scan described here. It differs from the event's scan_id when a newer completed scan had replaced the allowed one, or the allowed scan was no longer on record.

      - `content_hash: optional string or null`

        A fingerprint of the scanned files: scans with the same value scanned the same content. Null when the scan had not completed, or was recorded before fingerprints were kept.

      - `reason: optional string or null`

        The main reason code behind the scan's own warn or fail verdict, for example "covert-record-tampering".

      - `secondary_reasons: optional array of string`

        Further reason codes the scan reported.

    - `skill_id: optional string or null`

      Identifier of the skill; null when it could not be looked up.

    - `skill_name: optional string or null`

      Name of the skill (its SKILL.md name, as on the other skill activities).

  - `ClaudeSkillServedVersionUpdated object`

    A skill's served version, the version that members get, was updated: an administrator or the owner chose a version, a saved version became the served version, or an accepted library submission was published into the skill. A new version that is served as soon as it is saved may appear only as claude_skill_version_created.

    For a skill that works as a plugin, claude_plugin_served_version_updated is
    recorded instead.

    - `type: optional "claude_skill_served_version_updated"`

      default: claude_skill_served_version_updated

    - `actor: APIActor or UserActor or UnauthenticatedUserActor or 9 more`

      - `APIActor object`

        - `type: optional "api_actor"`

          default: api_actor

        - `api_key_id: string`

        - `ip_address: string`

        - `user_agent: string`

      - `UserActor object`

        - `type: optional "user_actor"`

          default: user_actor

        - `email_address: string`

          format: email

        - `ip_address: string`

        - `user_agent: string`

        - `user_id: string`

      - `UnauthenticatedUserActor object`

        - `type: optional "unauthenticated_user_actor"`

          default: unauthenticated_user_actor

        - `ip_address: string`

        - `user_agent: string`

        - `unauthenticated_email_address: optional string or null`

          format: email

      - `AnthropicActor object`

        - `type: optional "anthropic_actor"`

          default: anthropic_actor

        - `email_address: optional string or null`

          format: email

      - `SystemActor object`

        Automated background processing performed by Anthropic systems, acting
        without a user or customer credential.

        - `type: optional "system_actor"`

          default: system_actor

        - `service: optional string or null`

          Name of the automated process that performed the action, when known.

      - `AgentActor object`

        An agent acting under its own identity rather than a user's.

        - `type: optional "agent_actor"`

          default: agent_actor

        - `agent_id: string`

          The agent's ID, such as "cagt_01HX...".

      - `AdminAPIKeyActor object`

        - `type: optional "admin_api_key_actor"`

          default: admin_api_key_actor

        - `admin_api_key_id: string`

        - `ip_address: string`

        - `user_agent: string`

      - `ServiceAccountActor object`

        - `type: optional "service_account_actor"`

          default: service_account_actor

        - `ip_address: string`

        - `service_account_id: string`

        - `user_agent: string`

      - `ScimDirectorySyncActor object`

        - `type: optional "scim_directory_sync_actor"`

          default: scim_directory_sync_actor

        - `directory_id: string`

        - `workos_event_id: string`

        - `idp_connection_type: optional string or null`

      - `FederatedIdentityActor object`

        A federated external workload authenticated via a verified OIDC token.

        Carries the verified issuer, subject, and audience claims from the
        presented JWT.

        - `type: optional "federated_identity_actor"`

          default: federated_identity_actor

        - `issuer: string`

        - `subject: string`

        - `audience: optional array of string`

        - `ip_address: optional string or null`

        - `user_agent: optional string or null`

      - `FederatedActor object`

        An external identity asserted by a trusted provider — a cloud-provider
        gateway or a customer-registered federation issuer — acting without an
        Anthropic-provisioned account or service account.

        - `type: optional "federated_actor"`

          default: federated_actor

        - `provider: Aws or Azure or Gcp or Oidc`

          - `Aws object`

            Asserting party: the AWS account the organization is bound to.

            - `type: optional "aws"`

              default: aws

            - `account_id: string`

            - `signed_principal: string`

              The AWS-signed ARN of the IAM principal that requested the token.

          - `Azure object`

            Asserting party: the Azure subscription the organization is bound to.

            - `type: optional "azure"`

              default: azure

            - `subscription_id: string`

          - `Gcp object`

            Asserting party: the GCP project the organization is bound to.

            - `type: optional "gcp"`

              default: gcp

            - `project_number: string`

          - `Oidc object`

            Asserting party: a customer-registered OIDC federation issuer.

            - `type: optional "oidc"`

              default: oidc

            - `issuer: optional string or null`

              The federation issuer's URL. Null when the presented credential failed verification.

        - `ip_address: optional string or null`

        - `subject: optional string or null`

          The provider's verified identifier for the caller; its form depends on the provider.

        - `user_agent: optional string or null`

      - `AttestedDeviceActor object`

        An attested mobile device authenticated via Apple App Attest.

        - `type: optional "attested_device_actor"`

          default: attested_device_actor

        - `external_client_id: string`

        - `kid_hash: string`

        - `ip_address: optional string or null`

        - `user_agent: optional string or null`

    - `scope: "organization" or "personal" or "unspecified"`

      Whether the skill is the member's own or the organization's.

      - `"organization"`

      - `"personal"`

      - `"unspecified"`

    - `to_skill_version: string`

      The number of the served version after the update.

    - `trigger: "library_publish" or "manual" or "save" or "unspecified"`

      What caused the update.

      - `"library_publish"`

      - `"manual"`

      - `"save"`

      - `"unspecified"`

    - `id: optional string`

      Unique identifier for the activity e.g. 'activity_abcd1234'

    - `created_at: optional string`

      When this activity occurred.

      format: date-time

    - `from_skill_version: optional string or null`

      The number of the served version before the update; the same as to_skill_version when that version was already being served. Unset when the skill had no served version or the number could not be read.

    - `organization_id: optional string or null`

      Organization ID this activity is associated with

    - `organization_uuid: optional string or null`

      Organization UUID where the activity occurred. Null when the activity is not tied to an organization (for example, login and logout events or calls to the Compliance API).

    - `owner_user_id: optional string or null`

      The member who owns the skill; unset for an organization-owned skill.

    - `skill_id: optional string or null`

      The skill whose served version was updated.

    - `skill_name: optional string or null`

      The name of the skill whose served version was updated.

  - `ClaudeSkillVersionCreated object`

    A new version of a skill was created.

    For a skill that works as a plugin, claude_plugin_version_created is
    recorded instead.

    - `type: optional "claude_skill_version_created"`

      default: claude_skill_version_created

    - `actor: APIActor or UserActor or UnauthenticatedUserActor or 9 more`

      - `APIActor object`

        - `type: optional "api_actor"`

          default: api_actor

        - `api_key_id: string`

        - `ip_address: string`

        - `user_agent: string`

      - `UserActor object`

        - `type: optional "user_actor"`

          default: user_actor

        - `email_address: string`

          format: email

        - `ip_address: string`

        - `user_agent: string`

        - `user_id: string`

      - `UnauthenticatedUserActor object`

        - `type: optional "unauthenticated_user_actor"`

          default: unauthenticated_user_actor

        - `ip_address: string`

        - `user_agent: string`

        - `unauthenticated_email_address: optional string or null`

          format: email

      - `AnthropicActor object`

        - `type: optional "anthropic_actor"`

          default: anthropic_actor

        - `email_address: optional string or null`

          format: email

      - `SystemActor object`

        Automated background processing performed by Anthropic systems, acting
        without a user or customer credential.

        - `type: optional "system_actor"`

          default: system_actor

        - `service: optional string or null`

          Name of the automated process that performed the action, when known.

      - `AgentActor object`

        An agent acting under its own identity rather than a user's.

        - `type: optional "agent_actor"`

          default: agent_actor

        - `agent_id: string`

          The agent's ID, such as "cagt_01HX...".

      - `AdminAPIKeyActor object`

        - `type: optional "admin_api_key_actor"`

          default: admin_api_key_actor

        - `admin_api_key_id: string`

        - `ip_address: string`

        - `user_agent: string`

      - `ServiceAccountActor object`

        - `type: optional "service_account_actor"`

          default: service_account_actor

        - `ip_address: string`

        - `service_account_id: string`

        - `user_agent: string`

      - `ScimDirectorySyncActor object`

        - `type: optional "scim_directory_sync_actor"`

          default: scim_directory_sync_actor

        - `directory_id: string`

        - `workos_event_id: string`

        - `idp_connection_type: optional string or null`

      - `FederatedIdentityActor object`

        A federated external workload authenticated via a verified OIDC token.

        Carries the verified issuer, subject, and audience claims from the
        presented JWT.

        - `type: optional "federated_identity_actor"`

          default: federated_identity_actor

        - `issuer: string`

        - `subject: string`

        - `audience: optional array of string`

        - `ip_address: optional string or null`

        - `user_agent: optional string or null`

      - `FederatedActor object`

        An external identity asserted by a trusted provider — a cloud-provider
        gateway or a customer-registered federation issuer — acting without an
        Anthropic-provisioned account or service account.

        - `type: optional "federated_actor"`

          default: federated_actor

        - `provider: Aws or Azure or Gcp or Oidc`

          - `Aws object`

            Asserting party: the AWS account the organization is bound to.

            - `type: optional "aws"`

              default: aws

            - `account_id: string`

            - `signed_principal: string`

              The AWS-signed ARN of the IAM principal that requested the token.

          - `Azure object`

            Asserting party: the Azure subscription the organization is bound to.

            - `type: optional "azure"`

              default: azure

            - `subscription_id: string`

          - `Gcp object`

            Asserting party: the GCP project the organization is bound to.

            - `type: optional "gcp"`

              default: gcp

            - `project_number: string`

          - `Oidc object`

            Asserting party: a customer-registered OIDC federation issuer.

            - `type: optional "oidc"`

              default: oidc

            - `issuer: optional string or null`

              The federation issuer's URL. Null when the presented credential failed verification.

        - `ip_address: optional string or null`

        - `subject: optional string or null`

          The provider's verified identifier for the caller; its form depends on the provider.

        - `user_agent: optional string or null`

      - `AttestedDeviceActor object`

        An attested mobile device authenticated via Apple App Attest.

        - `type: optional "attested_device_actor"`

          default: attested_device_actor

        - `external_client_id: string`

        - `kid_hash: string`

        - `ip_address: optional string or null`

        - `user_agent: optional string or null`

    - `scope: "organization" or "personal" or "unspecified"`

      Whether the skill is the member's own or the organization's.

      - `"organization"`

      - `"personal"`

      - `"unspecified"`

    - `skill_version: string`

      The number of the new version.

    - `id: optional string`

      Unique identifier for the activity e.g. 'activity_abcd1234'

    - `created_at: optional string`

      When this activity occurred.

      format: date-time

    - `organization_id: optional string or null`

      Organization ID this activity is associated with

    - `organization_uuid: optional string or null`

      Organization UUID where the activity occurred. Null when the activity is not tied to an organization (for example, login and logout events or calls to the Compliance API).

    - `owner_user_id: optional string or null`

      The member who owns the skill; unset for an organization-owned skill.

    - `skill_id: optional string or null`

      The skill that gained a version.

    - `skill_name: optional string or null`

      The name of the skill that gained a version.

  - `ClaudeSurveyClosed object`

    An organization admin closed an in-app survey before its end date, ending the collection of responses; a survey that reaches its end date records no event.

    - `type: optional "claude_survey_closed"`

      default: claude_survey_closed

    - `actor: APIActor or UserActor or UnauthenticatedUserActor or 9 more`

      - `APIActor object`

        - `type: optional "api_actor"`

          default: api_actor

        - `api_key_id: string`

        - `ip_address: string`

        - `user_agent: string`

      - `UserActor object`

        - `type: optional "user_actor"`

          default: user_actor

        - `email_address: string`

          format: email

        - `ip_address: string`

        - `user_agent: string`

        - `user_id: string`

      - `UnauthenticatedUserActor object`

        - `type: optional "unauthenticated_user_actor"`

          default: unauthenticated_user_actor

        - `ip_address: string`

        - `user_agent: string`

        - `unauthenticated_email_address: optional string or null`

          format: email

      - `AnthropicActor object`

        - `type: optional "anthropic_actor"`

          default: anthropic_actor

        - `email_address: optional string or null`

          format: email

      - `SystemActor object`

        Automated background processing performed by Anthropic systems, acting
        without a user or customer credential.

        - `type: optional "system_actor"`

          default: system_actor

        - `service: optional string or null`

          Name of the automated process that performed the action, when known.

      - `AgentActor object`

        An agent acting under its own identity rather than a user's.

        - `type: optional "agent_actor"`

          default: agent_actor

        - `agent_id: string`

          The agent's ID, such as "cagt_01HX...".

      - `AdminAPIKeyActor object`

        - `type: optional "admin_api_key_actor"`

          default: admin_api_key_actor

        - `admin_api_key_id: string`

        - `ip_address: string`

        - `user_agent: string`

      - `ServiceAccountActor object`

        - `type: optional "service_account_actor"`

          default: service_account_actor

        - `ip_address: string`

        - `service_account_id: string`

        - `user_agent: string`

      - `ScimDirectorySyncActor object`

        - `type: optional "scim_directory_sync_actor"`

          default: scim_directory_sync_actor

        - `directory_id: string`

        - `workos_event_id: string`

        - `idp_connection_type: optional string or null`

      - `FederatedIdentityActor object`

        A federated external workload authenticated via a verified OIDC token.

        Carries the verified issuer, subject, and audience claims from the
        presented JWT.

        - `type: optional "federated_identity_actor"`

          default: federated_identity_actor

        - `issuer: string`

        - `subject: string`

        - `audience: optional array of string`

        - `ip_address: optional string or null`

        - `user_agent: optional string or null`

      - `FederatedActor object`

        An external identity asserted by a trusted provider — a cloud-provider
        gateway or a customer-registered federation issuer — acting without an
        Anthropic-provisioned account or service account.

        - `type: optional "federated_actor"`

          default: federated_actor

        - `provider: Aws or Azure or Gcp or Oidc`

          - `Aws object`

            Asserting party: the AWS account the organization is bound to.

            - `type: optional "aws"`

              default: aws

            - `account_id: string`

            - `signed_principal: string`

              The AWS-signed ARN of the IAM principal that requested the token.

          - `Azure object`

            Asserting party: the Azure subscription the organization is bound to.

            - `type: optional "azure"`

              default: azure

            - `subscription_id: string`

          - `Gcp object`

            Asserting party: the GCP project the organization is bound to.

            - `type: optional "gcp"`

              default: gcp

            - `project_number: string`

          - `Oidc object`

            Asserting party: a customer-registered OIDC federation issuer.

            - `type: optional "oidc"`

              default: oidc

            - `issuer: optional string or null`

              The federation issuer's URL. Null when the presented credential failed verification.

        - `ip_address: optional string or null`

        - `subject: optional string or null`

          The provider's verified identifier for the caller; its form depends on the provider.

        - `user_agent: optional string or null`

      - `AttestedDeviceActor object`

        An attested mobile device authenticated via Apple App Attest.

        - `type: optional "attested_device_actor"`

          default: attested_device_actor

        - `external_client_id: string`

        - `kid_hash: string`

        - `ip_address: optional string or null`

        - `user_agent: optional string or null`

    - `survey_id: string`

      Tagged ID of the closed survey, e.g. "srvy_01HX...".

    - `id: optional string`

      Unique identifier for the activity e.g. 'activity_abcd1234'

    - `created_at: optional string`

      When this activity occurred.

      format: date-time

    - `organization_id: optional string or null`

      Organization ID this activity is associated with

    - `organization_uuid: optional string or null`

      Organization UUID where the activity occurred. Null when the activity is not tied to an organization (for example, login and logout events or calls to the Compliance API).

  - `ClaudeSurveyCreated object`

    An organization admin launched an in-app survey to its chosen audience, opening it immediately or at a scheduled start time.

    - `type: optional "claude_survey_created"`

      default: claude_survey_created

    - `actor: APIActor or UserActor or UnauthenticatedUserActor or 9 more`

      - `APIActor object`

        - `type: optional "api_actor"`

          default: api_actor

        - `api_key_id: string`

        - `ip_address: string`

        - `user_agent: string`

      - `UserActor object`

        - `type: optional "user_actor"`

          default: user_actor

        - `email_address: string`

          format: email

        - `ip_address: string`

        - `user_agent: string`

        - `user_id: string`

      - `UnauthenticatedUserActor object`

        - `type: optional "unauthenticated_user_actor"`

          default: unauthenticated_user_actor

        - `ip_address: string`

        - `user_agent: string`

        - `unauthenticated_email_address: optional string or null`

          format: email

      - `AnthropicActor object`

        - `type: optional "anthropic_actor"`

          default: anthropic_actor

        - `email_address: optional string or null`

          format: email

      - `SystemActor object`

        Automated background processing performed by Anthropic systems, acting
        without a user or customer credential.

        - `type: optional "system_actor"`

          default: system_actor

        - `service: optional string or null`

          Name of the automated process that performed the action, when known.

      - `AgentActor object`

        An agent acting under its own identity rather than a user's.

        - `type: optional "agent_actor"`

          default: agent_actor

        - `agent_id: string`

          The agent's ID, such as "cagt_01HX...".

      - `AdminAPIKeyActor object`

        - `type: optional "admin_api_key_actor"`

          default: admin_api_key_actor

        - `admin_api_key_id: string`

        - `ip_address: string`

        - `user_agent: string`

      - `ServiceAccountActor object`

        - `type: optional "service_account_actor"`

          default: service_account_actor

        - `ip_address: string`

        - `service_account_id: string`

        - `user_agent: string`

      - `ScimDirectorySyncActor object`

        - `type: optional "scim_directory_sync_actor"`

          default: scim_directory_sync_actor

        - `directory_id: string`

        - `workos_event_id: string`

        - `idp_connection_type: optional string or null`

      - `FederatedIdentityActor object`

        A federated external workload authenticated via a verified OIDC token.

        Carries the verified issuer, subject, and audience claims from the
        presented JWT.

        - `type: optional "federated_identity_actor"`

          default: federated_identity_actor

        - `issuer: string`

        - `subject: string`

        - `audience: optional array of string`

        - `ip_address: optional string or null`

        - `user_agent: optional string or null`

      - `FederatedActor object`

        An external identity asserted by a trusted provider — a cloud-provider
        gateway or a customer-registered federation issuer — acting without an
        Anthropic-provisioned account or service account.

        - `type: optional "federated_actor"`

          default: federated_actor

        - `provider: Aws or Azure or Gcp or Oidc`

          - `Aws object`

            Asserting party: the AWS account the organization is bound to.

            - `type: optional "aws"`

              default: aws

            - `account_id: string`

            - `signed_principal: string`

              The AWS-signed ARN of the IAM principal that requested the token.

          - `Azure object`

            Asserting party: the Azure subscription the organization is bound to.

            - `type: optional "azure"`

              default: azure

            - `subscription_id: string`

          - `Gcp object`

            Asserting party: the GCP project the organization is bound to.

            - `type: optional "gcp"`

              default: gcp

            - `project_number: string`

          - `Oidc object`

            Asserting party: a customer-registered OIDC federation issuer.

            - `type: optional "oidc"`

              default: oidc

            - `issuer: optional string or null`

              The federation issuer's URL. Null when the presented credential failed verification.

        - `ip_address: optional string or null`

        - `subject: optional string or null`

          The provider's verified identifier for the caller; its form depends on the provider.

        - `user_agent: optional string or null`

      - `AttestedDeviceActor object`

        An attested mobile device authenticated via Apple App Attest.

        - `type: optional "attested_device_actor"`

          default: attested_device_actor

        - `external_client_id: string`

        - `kid_hash: string`

        - `ip_address: optional string or null`

        - `user_agent: optional string or null`

    - `all_members: boolean`

      Whether the survey was opened to every member of the organization. When false, it was opened to members who, at launch, were in any of the selected groups, departments, or cost centers.

    - `survey_id: string`

      Tagged ID of the created survey, e.g. "srvy_01HX...".

    - `id: optional string`

      Unique identifier for the activity e.g. 'activity_abcd1234'

    - `audience_cost_centers: optional array of string`

      Cost center values the admin selected, exactly as the organization's identity provider sends them through SCIM. Empty when the survey did not target by cost center.

    - `audience_departments: optional array of string`

      Department values the admin selected, exactly as the organization's identity provider sends them through SCIM. Empty when the survey did not target by department.

    - `audience_group_ids: optional array of string`

      Tagged IDs of the groups the survey was opened to, e.g. "rbac_group_01HX...".

    - `created_at: optional string`

      When this activity occurred.

      format: date-time

    - `organization_id: optional string or null`

      Organization ID this activity is associated with

    - `organization_uuid: optional string or null`

      Organization UUID where the activity occurred. Null when the activity is not tied to an organization (for example, login and logout events or calls to the Compliance API).

    - `survey_name: string`

      **Deprecated**

      Always empty: the survey's name is no longer recorded. Use `survey_id` to identify the survey.

  - `ClaudeSurveyDeleted object`

    An organization admin permanently deleted a closed in-app survey together with every response collected for it.

    - `type: optional "claude_survey_deleted"`

      default: claude_survey_deleted

    - `actor: APIActor or UserActor or UnauthenticatedUserActor or 9 more`

      - `APIActor object`

        - `type: optional "api_actor"`

          default: api_actor

        - `api_key_id: string`

        - `ip_address: string`

        - `user_agent: string`

      - `UserActor object`

        - `type: optional "user_actor"`

          default: user_actor

        - `email_address: string`

          format: email

        - `ip_address: string`

        - `user_agent: string`

        - `user_id: string`

      - `UnauthenticatedUserActor object`

        - `type: optional "unauthenticated_user_actor"`

          default: unauthenticated_user_actor

        - `ip_address: string`

        - `user_agent: string`

        - `unauthenticated_email_address: optional string or null`

          format: email

      - `AnthropicActor object`

        - `type: optional "anthropic_actor"`

          default: anthropic_actor

        - `email_address: optional string or null`

          format: email

      - `SystemActor object`

        Automated background processing performed by Anthropic systems, acting
        without a user or customer credential.

        - `type: optional "system_actor"`

          default: system_actor

        - `service: optional string or null`

          Name of the automated process that performed the action, when known.

      - `AgentActor object`

        An agent acting under its own identity rather than a user's.

        - `type: optional "agent_actor"`

          default: agent_actor

        - `agent_id: string`

          The agent's ID, such as "cagt_01HX...".

      - `AdminAPIKeyActor object`

        - `type: optional "admin_api_key_actor"`

          default: admin_api_key_actor

        - `admin_api_key_id: string`

        - `ip_address: string`

        - `user_agent: string`

      - `ServiceAccountActor object`

        - `type: optional "service_account_actor"`

          default: service_account_actor

        - `ip_address: string`

        - `service_account_id: string`

        - `user_agent: string`

      - `ScimDirectorySyncActor object`

        - `type: optional "scim_directory_sync_actor"`

          default: scim_directory_sync_actor

        - `directory_id: string`

        - `workos_event_id: string`

        - `idp_connection_type: optional string or null`

      - `FederatedIdentityActor object`

        A federated external workload authenticated via a verified OIDC token.

        Carries the verified issuer, subject, and audience claims from the
        presented JWT.

        - `type: optional "federated_identity_actor"`

          default: federated_identity_actor

        - `issuer: string`

        - `subject: string`

        - `audience: optional array of string`

        - `ip_address: optional string or null`

        - `user_agent: optional string or null`

      - `FederatedActor object`

        An external identity asserted by a trusted provider — a cloud-provider
        gateway or a customer-registered federation issuer — acting without an
        Anthropic-provisioned account or service account.

        - `type: optional "federated_actor"`

          default: federated_actor

        - `provider: Aws or Azure or Gcp or Oidc`

          - `Aws object`

            Asserting party: the AWS account the organization is bound to.

            - `type: optional "aws"`

              default: aws

            - `account_id: string`

            - `signed_principal: string`

              The AWS-signed ARN of the IAM principal that requested the token.

          - `Azure object`

            Asserting party: the Azure subscription the organization is bound to.

            - `type: optional "azure"`

              default: azure

            - `subscription_id: string`

          - `Gcp object`

            Asserting party: the GCP project the organization is bound to.

            - `type: optional "gcp"`

              default: gcp

            - `project_number: string`

          - `Oidc object`

            Asserting party: a customer-registered OIDC federation issuer.

            - `type: optional "oidc"`

              default: oidc

            - `issuer: optional string or null`

              The federation issuer's URL. Null when the presented credential failed verification.

        - `ip_address: optional string or null`

        - `subject: optional string or null`

          The provider's verified identifier for the caller; its form depends on the provider.

        - `user_agent: optional string or null`

      - `AttestedDeviceActor object`

        An attested mobile device authenticated via Apple App Attest.

        - `type: optional "attested_device_actor"`

          default: attested_device_actor

        - `external_client_id: string`

        - `kid_hash: string`

        - `ip_address: optional string or null`

        - `user_agent: optional string or null`

    - `response_count: number`

      The number of submitted responses that were deleted with the survey.

    - `survey_id: string`

      Tagged ID of the deleted survey, e.g. "srvy_01HX...".

    - `id: optional string`

      Unique identifier for the activity e.g. 'activity_abcd1234'

    - `created_at: optional string`

      When this activity occurred.

      format: date-time

    - `organization_id: optional string or null`

      Organization ID this activity is associated with

    - `organization_uuid: optional string or null`

      Organization UUID where the activity occurred. Null when the activity is not tied to an organization (for example, login and logout events or calls to the Compliance API).

  - `ClaudeSurveyResponseSubmitted object`

    A member submitted their response to an in-app survey run by their organization; the record omits the response content, and a retried submission can produce more than one record for the same response.

    - `type: optional "claude_survey_response_submitted"`

      default: claude_survey_response_submitted

    - `actor: APIActor or UserActor or UnauthenticatedUserActor or 9 more`

      - `APIActor object`

        - `type: optional "api_actor"`

          default: api_actor

        - `api_key_id: string`

        - `ip_address: string`

        - `user_agent: string`

      - `UserActor object`

        - `type: optional "user_actor"`

          default: user_actor

        - `email_address: string`

          format: email

        - `ip_address: string`

        - `user_agent: string`

        - `user_id: string`

      - `UnauthenticatedUserActor object`

        - `type: optional "unauthenticated_user_actor"`

          default: unauthenticated_user_actor

        - `ip_address: string`

        - `user_agent: string`

        - `unauthenticated_email_address: optional string or null`

          format: email

      - `AnthropicActor object`

        - `type: optional "anthropic_actor"`

          default: anthropic_actor

        - `email_address: optional string or null`

          format: email

      - `SystemActor object`

        Automated background processing performed by Anthropic systems, acting
        without a user or customer credential.

        - `type: optional "system_actor"`

          default: system_actor

        - `service: optional string or null`

          Name of the automated process that performed the action, when known.

      - `AgentActor object`

        An agent acting under its own identity rather than a user's.

        - `type: optional "agent_actor"`

          default: agent_actor

        - `agent_id: string`

          The agent's ID, such as "cagt_01HX...".

      - `AdminAPIKeyActor object`

        - `type: optional "admin_api_key_actor"`

          default: admin_api_key_actor

        - `admin_api_key_id: string`

        - `ip_address: string`

        - `user_agent: string`

      - `ServiceAccountActor object`

        - `type: optional "service_account_actor"`

          default: service_account_actor

        - `ip_address: string`

        - `service_account_id: string`

        - `user_agent: string`

      - `ScimDirectorySyncActor object`

        - `type: optional "scim_directory_sync_actor"`

          default: scim_directory_sync_actor

        - `directory_id: string`

        - `workos_event_id: string`

        - `idp_connection_type: optional string or null`

      - `FederatedIdentityActor object`

        A federated external workload authenticated via a verified OIDC token.

        Carries the verified issuer, subject, and audience claims from the
        presented JWT.

        - `type: optional "federated_identity_actor"`

          default: federated_identity_actor

        - `issuer: string`

        - `subject: string`

        - `audience: optional array of string`

        - `ip_address: optional string or null`

        - `user_agent: optional string or null`

      - `FederatedActor object`

        An external identity asserted by a trusted provider — a cloud-provider
        gateway or a customer-registered federation issuer — acting without an
        Anthropic-provisioned account or service account.

        - `type: optional "federated_actor"`

          default: federated_actor

        - `provider: Aws or Azure or Gcp or Oidc`

          - `Aws object`

            Asserting party: the AWS account the organization is bound to.

            - `type: optional "aws"`

              default: aws

            - `account_id: string`

            - `signed_principal: string`

              The AWS-signed ARN of the IAM principal that requested the token.

          - `Azure object`

            Asserting party: the Azure subscription the organization is bound to.

            - `type: optional "azure"`

              default: azure

            - `subscription_id: string`

          - `Gcp object`

            Asserting party: the GCP project the organization is bound to.

            - `type: optional "gcp"`

              default: gcp

            - `project_number: string`

          - `Oidc object`

            Asserting party: a customer-registered OIDC federation issuer.

            - `type: optional "oidc"`

              default: oidc

            - `issuer: optional string or null`

              The federation issuer's URL. Null when the presented credential failed verification.

        - `ip_address: optional string or null`

        - `subject: optional string or null`

          The provider's verified identifier for the caller; its form depends on the provider.

        - `user_agent: optional string or null`

      - `AttestedDeviceActor object`

        An attested mobile device authenticated via Apple App Attest.

        - `type: optional "attested_device_actor"`

          default: attested_device_actor

        - `external_client_id: string`

        - `kid_hash: string`

        - `ip_address: optional string or null`

        - `user_agent: optional string or null`

    - `survey_id: string`

      Tagged ID of the survey that was answered, e.g. "srvy_01HX...".

    - `id: optional string`

      Unique identifier for the activity e.g. 'activity_abcd1234'

    - `created_at: optional string`

      When this activity occurred.

      format: date-time

    - `organization_id: optional string or null`

      Organization ID this activity is associated with

    - `organization_uuid: optional string or null`

      Organization UUID where the activity occurred. Null when the activity is not tied to an organization (for example, login and logout events or calls to the Compliance API).

  - `ClaudeSurveyResponsesExported object`

    An organization admin downloaded a survey's responses as a CSV file, one row per response with the member's email address (blank if it is no longer available, for example because they left the organization), the groups, department and cost center they were invited through, the product they answered in, the submission time, and their answers.

    - `type: optional "claude_survey_responses_exported"`

      default: claude_survey_responses_exported

    - `actor: APIActor or UserActor or UnauthenticatedUserActor or 9 more`

      - `APIActor object`

        - `type: optional "api_actor"`

          default: api_actor

        - `api_key_id: string`

        - `ip_address: string`

        - `user_agent: string`

      - `UserActor object`

        - `type: optional "user_actor"`

          default: user_actor

        - `email_address: string`

          format: email

        - `ip_address: string`

        - `user_agent: string`

        - `user_id: string`

      - `UnauthenticatedUserActor object`

        - `type: optional "unauthenticated_user_actor"`

          default: unauthenticated_user_actor

        - `ip_address: string`

        - `user_agent: string`

        - `unauthenticated_email_address: optional string or null`

          format: email

      - `AnthropicActor object`

        - `type: optional "anthropic_actor"`

          default: anthropic_actor

        - `email_address: optional string or null`

          format: email

      - `SystemActor object`

        Automated background processing performed by Anthropic systems, acting
        without a user or customer credential.

        - `type: optional "system_actor"`

          default: system_actor

        - `service: optional string or null`

          Name of the automated process that performed the action, when known.

      - `AgentActor object`

        An agent acting under its own identity rather than a user's.

        - `type: optional "agent_actor"`

          default: agent_actor

        - `agent_id: string`

          The agent's ID, such as "cagt_01HX...".

      - `AdminAPIKeyActor object`

        - `type: optional "admin_api_key_actor"`

          default: admin_api_key_actor

        - `admin_api_key_id: string`

        - `ip_address: string`

        - `user_agent: string`

      - `ServiceAccountActor object`

        - `type: optional "service_account_actor"`

          default: service_account_actor

        - `ip_address: string`

        - `service_account_id: string`

        - `user_agent: string`

      - `ScimDirectorySyncActor object`

        - `type: optional "scim_directory_sync_actor"`

          default: scim_directory_sync_actor

        - `directory_id: string`

        - `workos_event_id: string`

        - `idp_connection_type: optional string or null`

      - `FederatedIdentityActor object`

        A federated external workload authenticated via a verified OIDC token.

        Carries the verified issuer, subject, and audience claims from the
        presented JWT.

        - `type: optional "federated_identity_actor"`

          default: federated_identity_actor

        - `issuer: string`

        - `subject: string`

        - `audience: optional array of string`

        - `ip_address: optional string or null`

        - `user_agent: optional string or null`

      - `FederatedActor object`

        An external identity asserted by a trusted provider — a cloud-provider
        gateway or a customer-registered federation issuer — acting without an
        Anthropic-provisioned account or service account.

        - `type: optional "federated_actor"`

          default: federated_actor

        - `provider: Aws or Azure or Gcp or Oidc`

          - `Aws object`

            Asserting party: the AWS account the organization is bound to.

            - `type: optional "aws"`

              default: aws

            - `account_id: string`

            - `signed_principal: string`

              The AWS-signed ARN of the IAM principal that requested the token.

          - `Azure object`

            Asserting party: the Azure subscription the organization is bound to.

            - `type: optional "azure"`

              default: azure

            - `subscription_id: string`

          - `Gcp object`

            Asserting party: the GCP project the organization is bound to.

            - `type: optional "gcp"`

              default: gcp

            - `project_number: string`

          - `Oidc object`

            Asserting party: a customer-registered OIDC federation issuer.

            - `type: optional "oidc"`

              default: oidc

            - `issuer: optional string or null`

              The federation issuer's URL. Null when the presented credential failed verification.

        - `ip_address: optional string or null`

        - `subject: optional string or null`

          The provider's verified identifier for the caller; its form depends on the provider.

        - `user_agent: optional string or null`

      - `AttestedDeviceActor object`

        An attested mobile device authenticated via Apple App Attest.

        - `type: optional "attested_device_actor"`

          default: attested_device_actor

        - `external_client_id: string`

        - `kid_hash: string`

        - `ip_address: optional string or null`

        - `user_agent: optional string or null`

    - `response_count: number`

      The number of submitted responses included in the export.

    - `survey_id: string`

      Tagged ID of the exported survey, e.g. "srvy_01HX...".

    - `id: optional string`

      Unique identifier for the activity e.g. 'activity_abcd1234'

    - `created_at: optional string`

      When this activity occurred.

      format: date-time

    - `organization_id: optional string or null`

      Organization ID this activity is associated with

    - `organization_uuid: optional string or null`

      Organization UUID where the activity occurred. Null when the activity is not tied to an organization (for example, login and logout events or calls to the Compliance API).

  - `ClaudeUserSeatTierUpdated object`

    An organization member's seat tier was changed. A null `previous_seat_tier` means the member previously had no seat assigned; a null `current_seat_tier` means the seat was removed.

    - `type: optional "claude_user_seat_tier_updated"`

      default: claude_user_seat_tier_updated

    - `actor: APIActor or UserActor or UnauthenticatedUserActor or 9 more`

      - `APIActor object`

        - `type: optional "api_actor"`

          default: api_actor

        - `api_key_id: string`

        - `ip_address: string`

        - `user_agent: string`

      - `UserActor object`

        - `type: optional "user_actor"`

          default: user_actor

        - `email_address: string`

          format: email

        - `ip_address: string`

        - `user_agent: string`

        - `user_id: string`

      - `UnauthenticatedUserActor object`

        - `type: optional "unauthenticated_user_actor"`

          default: unauthenticated_user_actor

        - `ip_address: string`

        - `user_agent: string`

        - `unauthenticated_email_address: optional string or null`

          format: email

      - `AnthropicActor object`

        - `type: optional "anthropic_actor"`

          default: anthropic_actor

        - `email_address: optional string or null`

          format: email

      - `SystemActor object`

        Automated background processing performed by Anthropic systems, acting
        without a user or customer credential.

        - `type: optional "system_actor"`

          default: system_actor

        - `service: optional string or null`

          Name of the automated process that performed the action, when known.

      - `AgentActor object`

        An agent acting under its own identity rather than a user's.

        - `type: optional "agent_actor"`

          default: agent_actor

        - `agent_id: string`

          The agent's ID, such as "cagt_01HX...".

      - `AdminAPIKeyActor object`

        - `type: optional "admin_api_key_actor"`

          default: admin_api_key_actor

        - `admin_api_key_id: string`

        - `ip_address: string`

        - `user_agent: string`

      - `ServiceAccountActor object`

        - `type: optional "service_account_actor"`

          default: service_account_actor

        - `ip_address: string`

        - `service_account_id: string`

        - `user_agent: string`

      - `ScimDirectorySyncActor object`

        - `type: optional "scim_directory_sync_actor"`

          default: scim_directory_sync_actor

        - `directory_id: string`

        - `workos_event_id: string`

        - `idp_connection_type: optional string or null`

      - `FederatedIdentityActor object`

        A federated external workload authenticated via a verified OIDC token.

        Carries the verified issuer, subject, and audience claims from the
        presented JWT.

        - `type: optional "federated_identity_actor"`

          default: federated_identity_actor

        - `issuer: string`

        - `subject: string`

        - `audience: optional array of string`

        - `ip_address: optional string or null`

        - `user_agent: optional string or null`

      - `FederatedActor object`

        An external identity asserted by a trusted provider — a cloud-provider
        gateway or a customer-registered federation issuer — acting without an
        Anthropic-provisioned account or service account.

        - `type: optional "federated_actor"`

          default: federated_actor

        - `provider: Aws or Azure or Gcp or Oidc`

          - `Aws object`

            Asserting party: the AWS account the organization is bound to.

            - `type: optional "aws"`

              default: aws

            - `account_id: string`

            - `signed_principal: string`

              The AWS-signed ARN of the IAM principal that requested the token.

          - `Azure object`

            Asserting party: the Azure subscription the organization is bound to.

            - `type: optional "azure"`

              default: azure

            - `subscription_id: string`

          - `Gcp object`

            Asserting party: the GCP project the organization is bound to.

            - `type: optional "gcp"`

              default: gcp

            - `project_number: string`

          - `Oidc object`

            Asserting party: a customer-registered OIDC federation issuer.

            - `type: optional "oidc"`

              default: oidc

            - `issuer: optional string or null`

              The federation issuer's URL. Null when the presented credential failed verification.

        - `ip_address: optional string or null`

        - `subject: optional string or null`

          The provider's verified identifier for the caller; its form depends on the provider.

        - `user_agent: optional string or null`

      - `AttestedDeviceActor object`

        An attested mobile device authenticated via Apple App Attest.

        - `type: optional "attested_device_actor"`

          default: attested_device_actor

        - `external_client_id: string`

        - `kid_hash: string`

        - `ip_address: optional string or null`

        - `user_agent: optional string or null`

    - `user_email: string`

      Email address of the member at the time of the change.

    - `user_id: string`

      Tagged ID of the member whose seat tier changed.

    - `id: optional string`

      Unique identifier for the activity e.g. 'activity_abcd1234'

    - `created_at: optional string`

      When this activity occurred.

      format: date-time

    - `current_seat_tier: optional string or null`

      The member's seat tier after this change, or null if the seat was removed.

    - `organization_id: optional string or null`

      Organization ID this activity is associated with

    - `organization_uuid: optional string or null`

      Organization UUID where the activity occurred. Null when the activity is not tied to an organization (for example, login and logout events or calls to the Compliance API).

    - `previous_seat_tier: optional string or null`

      The member's seat tier before this change, or null if no seat was assigned.

  - `CliPluginExecPolicyUpdated object`

    Admin set or cleared the per-op permission ceiling for a plugin CLI.

    - `type: optional "cli_plugin_exec_policy_updated"`

      default: cli_plugin_exec_policy_updated

    - `actor: APIActor or UserActor or UnauthenticatedUserActor or 9 more`

      - `APIActor object`

        - `type: optional "api_actor"`

          default: api_actor

        - `api_key_id: string`

        - `ip_address: string`

        - `user_agent: string`

      - `UserActor object`

        - `type: optional "user_actor"`

          default: user_actor

        - `email_address: string`

          format: email

        - `ip_address: string`

        - `user_agent: string`

        - `user_id: string`

      - `UnauthenticatedUserActor object`

        - `type: optional "unauthenticated_user_actor"`

          default: unauthenticated_user_actor

        - `ip_address: string`

        - `user_agent: string`

        - `unauthenticated_email_address: optional string or null`

          format: email

      - `AnthropicActor object`

        - `type: optional "anthropic_actor"`

          default: anthropic_actor

        - `email_address: optional string or null`

          format: email

      - `SystemActor object`

        Automated background processing performed by Anthropic systems, acting
        without a user or customer credential.

        - `type: optional "system_actor"`

          default: system_actor

        - `service: optional string or null`

          Name of the automated process that performed the action, when known.

      - `AgentActor object`

        An agent acting under its own identity rather than a user's.

        - `type: optional "agent_actor"`

          default: agent_actor

        - `agent_id: string`

          The agent's ID, such as "cagt_01HX...".

      - `AdminAPIKeyActor object`

        - `type: optional "admin_api_key_actor"`

          default: admin_api_key_actor

        - `admin_api_key_id: string`

        - `ip_address: string`

        - `user_agent: string`

      - `ServiceAccountActor object`

        - `type: optional "service_account_actor"`

          default: service_account_actor

        - `ip_address: string`

        - `service_account_id: string`

        - `user_agent: string`

      - `ScimDirectorySyncActor object`

        - `type: optional "scim_directory_sync_actor"`

          default: scim_directory_sync_actor

        - `directory_id: string`

        - `workos_event_id: string`

        - `idp_connection_type: optional string or null`

      - `FederatedIdentityActor object`

        A federated external workload authenticated via a verified OIDC token.

        Carries the verified issuer, subject, and audience claims from the
        presented JWT.

        - `type: optional "federated_identity_actor"`

          default: federated_identity_actor

        - `issuer: string`

        - `subject: string`

        - `audience: optional array of string`

        - `ip_address: optional string or null`

        - `user_agent: optional string or null`

      - `FederatedActor object`

        An external identity asserted by a trusted provider — a cloud-provider
        gateway or a customer-registered federation issuer — acting without an
        Anthropic-provisioned account or service account.

        - `type: optional "federated_actor"`

          default: federated_actor

        - `provider: Aws or Azure or Gcp or Oidc`

          - `Aws object`

            Asserting party: the AWS account the organization is bound to.

            - `type: optional "aws"`

              default: aws

            - `account_id: string`

            - `signed_principal: string`

              The AWS-signed ARN of the IAM principal that requested the token.

          - `Azure object`

            Asserting party: the Azure subscription the organization is bound to.

            - `type: optional "azure"`

              default: azure

            - `subscription_id: string`

          - `Gcp object`

            Asserting party: the GCP project the organization is bound to.

            - `type: optional "gcp"`

              default: gcp

            - `project_number: string`

          - `Oidc object`

            Asserting party: a customer-registered OIDC federation issuer.

            - `type: optional "oidc"`

              default: oidc

            - `issuer: optional string or null`

              The federation issuer's URL. Null when the presented credential failed verification.

        - `ip_address: optional string or null`

        - `subject: optional string or null`

          The provider's verified identifier for the caller; its form depends on the provider.

        - `user_agent: optional string or null`

      - `AttestedDeviceActor object`

        An attested mobile device authenticated via Apple App Attest.

        - `type: optional "attested_device_actor"`

          default: attested_device_actor

        - `external_client_id: string`

        - `kid_hash: string`

        - `ip_address: optional string or null`

        - `user_agent: optional string or null`

    - `cli_name: string`

      CLI name as declared by the plugin manifest

    - `marketplace_id: string`

      Marketplace ID owning the plugin

    - `op_name: string`

      Op name (or '*' for the per-CLI default)

    - `plugin_id: string`

      Plugin ID resolved from the URL

    - `plugin_name: string`

      Plugin name within its marketplace

    - `id: optional string`

      Unique identifier for the activity e.g. 'activity_abcd1234'

    - `created_at: optional string`

      When this activity occurred.

      format: date-time

    - `max_permission: optional string or null`

      New max_permission value ('allow' | 'ask' | 'blocked'), or null when cleared

    - `organization_id: optional string or null`

      Organization ID this activity is associated with

    - `organization_uuid: optional string or null`

      Organization UUID where the activity occurred. Null when the activity is not tied to an organization (for example, login and logout events or calls to the Compliance API).

    - `previous_max_permission: optional string or null`

      Max permission the op had before this change ('allow' | 'ask' | 'blocked'), or null when no policy existed for the op

  - `ClaudeCommandCreated object`

    Command was created.

    - `type: optional "claude_command_created"`

      default: claude_command_created

    - `actor: APIActor or UserActor or UnauthenticatedUserActor or 9 more`

      - `APIActor object`

        - `type: optional "api_actor"`

          default: api_actor

        - `api_key_id: string`

        - `ip_address: string`

        - `user_agent: string`

      - `UserActor object`

        - `type: optional "user_actor"`

          default: user_actor

        - `email_address: string`

          format: email

        - `ip_address: string`

        - `user_agent: string`

        - `user_id: string`

      - `UnauthenticatedUserActor object`

        - `type: optional "unauthenticated_user_actor"`

          default: unauthenticated_user_actor

        - `ip_address: string`

        - `user_agent: string`

        - `unauthenticated_email_address: optional string or null`

          format: email

      - `AnthropicActor object`

        - `type: optional "anthropic_actor"`

          default: anthropic_actor

        - `email_address: optional string or null`

          format: email

      - `SystemActor object`

        Automated background processing performed by Anthropic systems, acting
        without a user or customer credential.

        - `type: optional "system_actor"`

          default: system_actor

        - `service: optional string or null`

          Name of the automated process that performed the action, when known.

      - `AgentActor object`

        An agent acting under its own identity rather than a user's.

        - `type: optional "agent_actor"`

          default: agent_actor

        - `agent_id: string`

          The agent's ID, such as "cagt_01HX...".

      - `AdminAPIKeyActor object`

        - `type: optional "admin_api_key_actor"`

          default: admin_api_key_actor

        - `admin_api_key_id: string`

        - `ip_address: string`

        - `user_agent: string`

      - `ServiceAccountActor object`

        - `type: optional "service_account_actor"`

          default: service_account_actor

        - `ip_address: string`

        - `service_account_id: string`

        - `user_agent: string`

      - `ScimDirectorySyncActor object`

        - `type: optional "scim_directory_sync_actor"`

          default: scim_directory_sync_actor

        - `directory_id: string`

        - `workos_event_id: string`

        - `idp_connection_type: optional string or null`

      - `FederatedIdentityActor object`

        A federated external workload authenticated via a verified OIDC token.

        Carries the verified issuer, subject, and audience claims from the
        presented JWT.

        - `type: optional "federated_identity_actor"`

          default: federated_identity_actor

        - `issuer: string`

        - `subject: string`

        - `audience: optional array of string`

        - `ip_address: optional string or null`

        - `user_agent: optional string or null`

      - `FederatedActor object`

        An external identity asserted by a trusted provider — a cloud-provider
        gateway or a customer-registered federation issuer — acting without an
        Anthropic-provisioned account or service account.

        - `type: optional "federated_actor"`

          default: federated_actor

        - `provider: Aws or Azure or Gcp or Oidc`

          - `Aws object`

            Asserting party: the AWS account the organization is bound to.

            - `type: optional "aws"`

              default: aws

            - `account_id: string`

            - `signed_principal: string`

              The AWS-signed ARN of the IAM principal that requested the token.

          - `Azure object`

            Asserting party: the Azure subscription the organization is bound to.

            - `type: optional "azure"`

              default: azure

            - `subscription_id: string`

          - `Gcp object`

            Asserting party: the GCP project the organization is bound to.

            - `type: optional "gcp"`

              default: gcp

            - `project_number: string`

          - `Oidc object`

            Asserting party: a customer-registered OIDC federation issuer.

            - `type: optional "oidc"`

              default: oidc

            - `issuer: optional string or null`

              The federation issuer's URL. Null when the presented credential failed verification.

        - `ip_address: optional string or null`

        - `subject: optional string or null`

          The provider's verified identifier for the caller; its form depends on the provider.

        - `user_agent: optional string or null`

      - `AttestedDeviceActor object`

        An attested mobile device authenticated via Apple App Attest.

        - `type: optional "attested_device_actor"`

          default: attested_device_actor

        - `external_client_id: string`

        - `kid_hash: string`

        - `ip_address: optional string or null`

        - `user_agent: optional string or null`

    - `id: optional string`

      Unique identifier for the activity e.g. 'activity_abcd1234'

    - `command_id: optional string or null`

    - `command_name: optional string or null`

    - `created_at: optional string`

      When this activity occurred.

      format: date-time

    - `organization_id: optional string or null`

      Organization ID this activity is associated with

    - `organization_uuid: optional string or null`

      Organization UUID where the activity occurred. Null when the activity is not tied to an organization (for example, login and logout events or calls to the Compliance API).

  - `ClaudeCommandDeleted object`

    Command was deleted.

    - `type: optional "claude_command_deleted"`

      default: claude_command_deleted

    - `actor: APIActor or UserActor or UnauthenticatedUserActor or 9 more`

      - `APIActor object`

        - `type: optional "api_actor"`

          default: api_actor

        - `api_key_id: string`

        - `ip_address: string`

        - `user_agent: string`

      - `UserActor object`

        - `type: optional "user_actor"`

          default: user_actor

        - `email_address: string`

          format: email

        - `ip_address: string`

        - `user_agent: string`

        - `user_id: string`

      - `UnauthenticatedUserActor object`

        - `type: optional "unauthenticated_user_actor"`

          default: unauthenticated_user_actor

        - `ip_address: string`

        - `user_agent: string`

        - `unauthenticated_email_address: optional string or null`

          format: email

      - `AnthropicActor object`

        - `type: optional "anthropic_actor"`

          default: anthropic_actor

        - `email_address: optional string or null`

          format: email

      - `SystemActor object`

        Automated background processing performed by Anthropic systems, acting
        without a user or customer credential.

        - `type: optional "system_actor"`

          default: system_actor

        - `service: optional string or null`

          Name of the automated process that performed the action, when known.

      - `AgentActor object`

        An agent acting under its own identity rather than a user's.

        - `type: optional "agent_actor"`

          default: agent_actor

        - `agent_id: string`

          The agent's ID, such as "cagt_01HX...".

      - `AdminAPIKeyActor object`

        - `type: optional "admin_api_key_actor"`

          default: admin_api_key_actor

        - `admin_api_key_id: string`

        - `ip_address: string`

        - `user_agent: string`

      - `ServiceAccountActor object`

        - `type: optional "service_account_actor"`

          default: service_account_actor

        - `ip_address: string`

        - `service_account_id: string`

        - `user_agent: string`

      - `ScimDirectorySyncActor object`

        - `type: optional "scim_directory_sync_actor"`

          default: scim_directory_sync_actor

        - `directory_id: string`

        - `workos_event_id: string`

        - `idp_connection_type: optional string or null`

      - `FederatedIdentityActor object`

        A federated external workload authenticated via a verified OIDC token.

        Carries the verified issuer, subject, and audience claims from the
        presented JWT.

        - `type: optional "federated_identity_actor"`

          default: federated_identity_actor

        - `issuer: string`

        - `subject: string`

        - `audience: optional array of string`

        - `ip_address: optional string or null`

        - `user_agent: optional string or null`

      - `FederatedActor object`

        An external identity asserted by a trusted provider — a cloud-provider
        gateway or a customer-registered federation issuer — acting without an
        Anthropic-provisioned account or service account.

        - `type: optional "federated_actor"`

          default: federated_actor

        - `provider: Aws or Azure or Gcp or Oidc`

          - `Aws object`

            Asserting party: the AWS account the organization is bound to.

            - `type: optional "aws"`

              default: aws

            - `account_id: string`

            - `signed_principal: string`

              The AWS-signed ARN of the IAM principal that requested the token.

          - `Azure object`

            Asserting party: the Azure subscription the organization is bound to.

            - `type: optional "azure"`

              default: azure

            - `subscription_id: string`

          - `Gcp object`

            Asserting party: the GCP project the organization is bound to.

            - `type: optional "gcp"`

              default: gcp

            - `project_number: string`

          - `Oidc object`

            Asserting party: a customer-registered OIDC federation issuer.

            - `type: optional "oidc"`

              default: oidc

            - `issuer: optional string or null`

              The federation issuer's URL. Null when the presented credential failed verification.

        - `ip_address: optional string or null`

        - `subject: optional string or null`

          The provider's verified identifier for the caller; its form depends on the provider.

        - `user_agent: optional string or null`

      - `AttestedDeviceActor object`

        An attested mobile device authenticated via Apple App Attest.

        - `type: optional "attested_device_actor"`

          default: attested_device_actor

        - `external_client_id: string`

        - `kid_hash: string`

        - `ip_address: optional string or null`

        - `user_agent: optional string or null`

    - `id: optional string`

      Unique identifier for the activity e.g. 'activity_abcd1234'

    - `command_id: optional string or null`

    - `command_name: optional string or null`

    - `created_at: optional string`

      When this activity occurred.

      format: date-time

    - `organization_id: optional string or null`

      Organization ID this activity is associated with

    - `organization_uuid: optional string or null`

      Organization UUID where the activity occurred. Null when the activity is not tied to an organization (for example, login and logout events or calls to the Compliance API).

  - `ClaudeCommandReplaced object`

    Command was replaced.

    - `type: optional "claude_command_replaced"`

      default: claude_command_replaced

    - `actor: APIActor or UserActor or UnauthenticatedUserActor or 9 more`

      - `APIActor object`

        - `type: optional "api_actor"`

          default: api_actor

        - `api_key_id: string`

        - `ip_address: string`

        - `user_agent: string`

      - `UserActor object`

        - `type: optional "user_actor"`

          default: user_actor

        - `email_address: string`

          format: email

        - `ip_address: string`

        - `user_agent: string`

        - `user_id: string`

      - `UnauthenticatedUserActor object`

        - `type: optional "unauthenticated_user_actor"`

          default: unauthenticated_user_actor

        - `ip_address: string`

        - `user_agent: string`

        - `unauthenticated_email_address: optional string or null`

          format: email

      - `AnthropicActor object`

        - `type: optional "anthropic_actor"`

          default: anthropic_actor

        - `email_address: optional string or null`

          format: email

      - `SystemActor object`

        Automated background processing performed by Anthropic systems, acting
        without a user or customer credential.

        - `type: optional "system_actor"`

          default: system_actor

        - `service: optional string or null`

          Name of the automated process that performed the action, when known.

      - `AgentActor object`

        An agent acting under its own identity rather than a user's.

        - `type: optional "agent_actor"`

          default: agent_actor

        - `agent_id: string`

          The agent's ID, such as "cagt_01HX...".

      - `AdminAPIKeyActor object`

        - `type: optional "admin_api_key_actor"`

          default: admin_api_key_actor

        - `admin_api_key_id: string`

        - `ip_address: string`

        - `user_agent: string`

      - `ServiceAccountActor object`

        - `type: optional "service_account_actor"`

          default: service_account_actor

        - `ip_address: string`

        - `service_account_id: string`

        - `user_agent: string`

      - `ScimDirectorySyncActor object`

        - `type: optional "scim_directory_sync_actor"`

          default: scim_directory_sync_actor

        - `directory_id: string`

        - `workos_event_id: string`

        - `idp_connection_type: optional string or null`

      - `FederatedIdentityActor object`

        A federated external workload authenticated via a verified OIDC token.

        Carries the verified issuer, subject, and audience claims from the
        presented JWT.

        - `type: optional "federated_identity_actor"`

          default: federated_identity_actor

        - `issuer: string`

        - `subject: string`

        - `audience: optional array of string`

        - `ip_address: optional string or null`

        - `user_agent: optional string or null`

      - `FederatedActor object`

        An external identity asserted by a trusted provider — a cloud-provider
        gateway or a customer-registered federation issuer — acting without an
        Anthropic-provisioned account or service account.

        - `type: optional "federated_actor"`

          default: federated_actor

        - `provider: Aws or Azure or Gcp or Oidc`

          - `Aws object`

            Asserting party: the AWS account the organization is bound to.

            - `type: optional "aws"`

              default: aws

            - `account_id: string`

            - `signed_principal: string`

              The AWS-signed ARN of the IAM principal that requested the token.

          - `Azure object`

            Asserting party: the Azure subscription the organization is bound to.

            - `type: optional "azure"`

              default: azure

            - `subscription_id: string`

          - `Gcp object`

            Asserting party: the GCP project the organization is bound to.

            - `type: optional "gcp"`

              default: gcp

            - `project_number: string`

          - `Oidc object`

            Asserting party: a customer-registered OIDC federation issuer.

            - `type: optional "oidc"`

              default: oidc

            - `issuer: optional string or null`

              The federation issuer's URL. Null when the presented credential failed verification.

        - `ip_address: optional string or null`

        - `subject: optional string or null`

          The provider's verified identifier for the caller; its form depends on the provider.

        - `user_agent: optional string or null`

      - `AttestedDeviceActor object`

        An attested mobile device authenticated via Apple App Attest.

        - `type: optional "attested_device_actor"`

          default: attested_device_actor

        - `external_client_id: string`

        - `kid_hash: string`

        - `ip_address: optional string or null`

        - `user_agent: optional string or null`

    - `id: optional string`

      Unique identifier for the activity e.g. 'activity_abcd1234'

    - `command_id: optional string or null`

    - `command_name: optional string or null`

    - `created_at: optional string`

      When this activity occurred.

      format: date-time

    - `organization_id: optional string or null`

      Organization ID this activity is associated with

    - `organization_uuid: optional string or null`

      Organization UUID where the activity occurred. Null when the activity is not tied to an organization (for example, login and logout events or calls to the Compliance API).

  - `ComplianceAPIAccessed object`

    Logging event auto-generated for each compliance API request.

    - `type: optional "compliance_api_accessed"`

      default: compliance_api_accessed

    - `actor: APIActor or UserActor or UnauthenticatedUserActor or 9 more`

      - `APIActor object`

        - `type: optional "api_actor"`

          default: api_actor

        - `api_key_id: string`

        - `ip_address: string`

        - `user_agent: string`

      - `UserActor object`

        - `type: optional "user_actor"`

          default: user_actor

        - `email_address: string`

          format: email

        - `ip_address: string`

        - `user_agent: string`

        - `user_id: string`

      - `UnauthenticatedUserActor object`

        - `type: optional "unauthenticated_user_actor"`

          default: unauthenticated_user_actor

        - `ip_address: string`

        - `user_agent: string`

        - `unauthenticated_email_address: optional string or null`

          format: email

      - `AnthropicActor object`

        - `type: optional "anthropic_actor"`

          default: anthropic_actor

        - `email_address: optional string or null`

          format: email

      - `SystemActor object`

        Automated background processing performed by Anthropic systems, acting
        without a user or customer credential.

        - `type: optional "system_actor"`

          default: system_actor

        - `service: optional string or null`

          Name of the automated process that performed the action, when known.

      - `AgentActor object`

        An agent acting under its own identity rather than a user's.

        - `type: optional "agent_actor"`

          default: agent_actor

        - `agent_id: string`

          The agent's ID, such as "cagt_01HX...".

      - `AdminAPIKeyActor object`

        - `type: optional "admin_api_key_actor"`

          default: admin_api_key_actor

        - `admin_api_key_id: string`

        - `ip_address: string`

        - `user_agent: string`

      - `ServiceAccountActor object`

        - `type: optional "service_account_actor"`

          default: service_account_actor

        - `ip_address: string`

        - `service_account_id: string`

        - `user_agent: string`

      - `ScimDirectorySyncActor object`

        - `type: optional "scim_directory_sync_actor"`

          default: scim_directory_sync_actor

        - `directory_id: string`

        - `workos_event_id: string`

        - `idp_connection_type: optional string or null`

      - `FederatedIdentityActor object`

        A federated external workload authenticated via a verified OIDC token.

        Carries the verified issuer, subject, and audience claims from the
        presented JWT.

        - `type: optional "federated_identity_actor"`

          default: federated_identity_actor

        - `issuer: string`

        - `subject: string`

        - `audience: optional array of string`

        - `ip_address: optional string or null`

        - `user_agent: optional string or null`

      - `FederatedActor object`

        An external identity asserted by a trusted provider — a cloud-provider
        gateway or a customer-registered federation issuer — acting without an
        Anthropic-provisioned account or service account.

        - `type: optional "federated_actor"`

          default: federated_actor

        - `provider: Aws or Azure or Gcp or Oidc`

          - `Aws object`

            Asserting party: the AWS account the organization is bound to.

            - `type: optional "aws"`

              default: aws

            - `account_id: string`

            - `signed_principal: string`

              The AWS-signed ARN of the IAM principal that requested the token.

          - `Azure object`

            Asserting party: the Azure subscription the organization is bound to.

            - `type: optional "azure"`

              default: azure

            - `subscription_id: string`

          - `Gcp object`

            Asserting party: the GCP project the organization is bound to.

            - `type: optional "gcp"`

              default: gcp

            - `project_number: string`

          - `Oidc object`

            Asserting party: a customer-registered OIDC federation issuer.

            - `type: optional "oidc"`

              default: oidc

            - `issuer: optional string or null`

              The federation issuer's URL. Null when the presented credential failed verification.

        - `ip_address: optional string or null`

        - `subject: optional string or null`

          The provider's verified identifier for the caller; its form depends on the provider.

        - `user_agent: optional string or null`

      - `AttestedDeviceActor object`

        An attested mobile device authenticated via Apple App Attest.

        - `type: optional "attested_device_actor"`

          default: attested_device_actor

        - `external_client_id: string`

        - `kid_hash: string`

        - `ip_address: optional string or null`

        - `user_agent: optional string or null`

    - `request_id: string`

      Identifier of the request, as returned in the response's request-id header

    - `request_method: "DELETE" or "GET" or "POST" or 2 more`

      HTTP method of the request

      - `"DELETE"`

      - `"GET"`

      - `"POST"`

      - `"PUT"`

      - `"unspecified"`

    - `status_code: number`

      HTTP status code

    - `url: string`

      Full URL that was requested, including any query string. A generated file's ID is replaced with `claude_gen_file_redacted.{chat ID}.{hash}`, where the hash is the hex SHA-256 of the whole `claude_gen_file_` ID. The hash, or both parts, are left out when they cannot be read from the ID that was sent.

    - `id: optional string`

      Unique identifier for the activity e.g. 'activity_abcd1234'

    - `created_at: optional string`

      When this activity occurred.

      format: date-time

    - `organization_id: optional string or null`

      Organization ID this activity is associated with

    - `organization_uuid: optional string or null`

      Organization UUID where the activity occurred. Null when the activity is not tied to an organization (for example, login and logout events or calls to the Compliance API).

    - `request_body: optional string or null`

      Serialized JSON request body

  - `ComplianceReviewCaseResponded object`

    A customer's response closed a review case through the Compliance API.

    - `type: optional "compliance_review_case_responded"`

      default: compliance_review_case_responded

    - `actor: APIActor or UserActor or UnauthenticatedUserActor or 9 more`

      - `APIActor object`

        - `type: optional "api_actor"`

          default: api_actor

        - `api_key_id: string`

        - `ip_address: string`

        - `user_agent: string`

      - `UserActor object`

        - `type: optional "user_actor"`

          default: user_actor

        - `email_address: string`

          format: email

        - `ip_address: string`

        - `user_agent: string`

        - `user_id: string`

      - `UnauthenticatedUserActor object`

        - `type: optional "unauthenticated_user_actor"`

          default: unauthenticated_user_actor

        - `ip_address: string`

        - `user_agent: string`

        - `unauthenticated_email_address: optional string or null`

          format: email

      - `AnthropicActor object`

        - `type: optional "anthropic_actor"`

          default: anthropic_actor

        - `email_address: optional string or null`

          format: email

      - `SystemActor object`

        Automated background processing performed by Anthropic systems, acting
        without a user or customer credential.

        - `type: optional "system_actor"`

          default: system_actor

        - `service: optional string or null`

          Name of the automated process that performed the action, when known.

      - `AgentActor object`

        An agent acting under its own identity rather than a user's.

        - `type: optional "agent_actor"`

          default: agent_actor

        - `agent_id: string`

          The agent's ID, such as "cagt_01HX...".

      - `AdminAPIKeyActor object`

        - `type: optional "admin_api_key_actor"`

          default: admin_api_key_actor

        - `admin_api_key_id: string`

        - `ip_address: string`

        - `user_agent: string`

      - `ServiceAccountActor object`

        - `type: optional "service_account_actor"`

          default: service_account_actor

        - `ip_address: string`

        - `service_account_id: string`

        - `user_agent: string`

      - `ScimDirectorySyncActor object`

        - `type: optional "scim_directory_sync_actor"`

          default: scim_directory_sync_actor

        - `directory_id: string`

        - `workos_event_id: string`

        - `idp_connection_type: optional string or null`

      - `FederatedIdentityActor object`

        A federated external workload authenticated via a verified OIDC token.

        Carries the verified issuer, subject, and audience claims from the
        presented JWT.

        - `type: optional "federated_identity_actor"`

          default: federated_identity_actor

        - `issuer: string`

        - `subject: string`

        - `audience: optional array of string`

        - `ip_address: optional string or null`

        - `user_agent: optional string or null`

      - `FederatedActor object`

        An external identity asserted by a trusted provider — a cloud-provider
        gateway or a customer-registered federation issuer — acting without an
        Anthropic-provisioned account or service account.

        - `type: optional "federated_actor"`

          default: federated_actor

        - `provider: Aws or Azure or Gcp or Oidc`

          - `Aws object`

            Asserting party: the AWS account the organization is bound to.

            - `type: optional "aws"`

              default: aws

            - `account_id: string`

            - `signed_principal: string`

              The AWS-signed ARN of the IAM principal that requested the token.

          - `Azure object`

            Asserting party: the Azure subscription the organization is bound to.

            - `type: optional "azure"`

              default: azure

            - `subscription_id: string`

          - `Gcp object`

            Asserting party: the GCP project the organization is bound to.

            - `type: optional "gcp"`

              default: gcp

            - `project_number: string`

          - `Oidc object`

            Asserting party: a customer-registered OIDC federation issuer.

            - `type: optional "oidc"`

              default: oidc

            - `issuer: optional string or null`

              The federation issuer's URL. Null when the presented credential failed verification.

        - `ip_address: optional string or null`

        - `subject: optional string or null`

          The provider's verified identifier for the caller; its form depends on the provider.

        - `user_agent: optional string or null`

      - `AttestedDeviceActor object`

        An attested mobile device authenticated via Apple App Attest.

        - `type: optional "attested_device_actor"`

          default: attested_device_actor

        - `external_client_id: string`

        - `kid_hash: string`

        - `ip_address: optional string or null`

        - `user_agent: optional string or null`

    - `case_id: string`

      ID of the review case that the response closed, prefixed `rvc_`.

    - `id: optional string`

      Unique identifier for the activity e.g. 'activity_abcd1234'

    - `created_at: optional string`

      When this activity occurred.

      format: date-time

    - `determination: optional "no_violation" or "unspecified" or "violation" or null`

      The customer's conclusion on the case as a whole, or null when the response has none.

      - `"no_violation"`

      - `"unspecified"`

      - `"violation"`

    - `organization_id: optional string or null`

      Organization ID this activity is associated with

    - `organization_uuid: optional string or null`

      Organization UUID where the activity occurred. Null when the activity is not tied to an organization (for example, login and logout events or calls to the Compliance API).

  - `CoworkSessionUpdated object`

    A Cowork session was updated.

    - `type: optional "cowork_session_updated"`

      default: cowork_session_updated

    - `actor: APIActor or UserActor or UnauthenticatedUserActor or 9 more`

      - `APIActor object`

        - `type: optional "api_actor"`

          default: api_actor

        - `api_key_id: string`

        - `ip_address: string`

        - `user_agent: string`

      - `UserActor object`

        - `type: optional "user_actor"`

          default: user_actor

        - `email_address: string`

          format: email

        - `ip_address: string`

        - `user_agent: string`

        - `user_id: string`

      - `UnauthenticatedUserActor object`

        - `type: optional "unauthenticated_user_actor"`

          default: unauthenticated_user_actor

        - `ip_address: string`

        - `user_agent: string`

        - `unauthenticated_email_address: optional string or null`

          format: email

      - `AnthropicActor object`

        - `type: optional "anthropic_actor"`

          default: anthropic_actor

        - `email_address: optional string or null`

          format: email

      - `SystemActor object`

        Automated background processing performed by Anthropic systems, acting
        without a user or customer credential.

        - `type: optional "system_actor"`

          default: system_actor

        - `service: optional string or null`

          Name of the automated process that performed the action, when known.

      - `AgentActor object`

        An agent acting under its own identity rather than a user's.

        - `type: optional "agent_actor"`

          default: agent_actor

        - `agent_id: string`

          The agent's ID, such as "cagt_01HX...".

      - `AdminAPIKeyActor object`

        - `type: optional "admin_api_key_actor"`

          default: admin_api_key_actor

        - `admin_api_key_id: string`

        - `ip_address: string`

        - `user_agent: string`

      - `ServiceAccountActor object`

        - `type: optional "service_account_actor"`

          default: service_account_actor

        - `ip_address: string`

        - `service_account_id: string`

        - `user_agent: string`

      - `ScimDirectorySyncActor object`

        - `type: optional "scim_directory_sync_actor"`

          default: scim_directory_sync_actor

        - `directory_id: string`

        - `workos_event_id: string`

        - `idp_connection_type: optional string or null`

      - `FederatedIdentityActor object`

        A federated external workload authenticated via a verified OIDC token.

        Carries the verified issuer, subject, and audience claims from the
        presented JWT.

        - `type: optional "federated_identity_actor"`

          default: federated_identity_actor

        - `issuer: string`

        - `subject: string`

        - `audience: optional array of string`

        - `ip_address: optional string or null`

        - `user_agent: optional string or null`

      - `FederatedActor object`

        An external identity asserted by a trusted provider — a cloud-provider
        gateway or a customer-registered federation issuer — acting without an
        Anthropic-provisioned account or service account.

        - `type: optional "federated_actor"`

          default: federated_actor

        - `provider: Aws or Azure or Gcp or Oidc`

          - `Aws object`

            Asserting party: the AWS account the organization is bound to.

            - `type: optional "aws"`

              default: aws

            - `account_id: string`

            - `signed_principal: string`

              The AWS-signed ARN of the IAM principal that requested the token.

          - `Azure object`

            Asserting party: the Azure subscription the organization is bound to.

            - `type: optional "azure"`

              default: azure

            - `subscription_id: string`

          - `Gcp object`

            Asserting party: the GCP project the organization is bound to.

            - `type: optional "gcp"`

              default: gcp

            - `project_number: string`

          - `Oidc object`

            Asserting party: a customer-registered OIDC federation issuer.

            - `type: optional "oidc"`

              default: oidc

            - `issuer: optional string or null`

              The federation issuer's URL. Null when the presented credential failed verification.

        - `ip_address: optional string or null`

        - `subject: optional string or null`

          The provider's verified identifier for the caller; its form depends on the provider.

        - `user_agent: optional string or null`

      - `AttestedDeviceActor object`

        An attested mobile device authenticated via Apple App Attest.

        - `type: optional "attested_device_actor"`

          default: attested_device_actor

        - `external_client_id: string`

        - `kid_hash: string`

        - `ip_address: optional string or null`

        - `user_agent: optional string or null`

    - `cowork_session_id: string`

      Tagged ID of the updated session, e.g. "sess_01HX...".

    - `id: optional string`

      Unique identifier for the activity e.g. 'activity_abcd1234'

    - `claude_project_id: optional string or null`

      Tagged ID of the project the session was moved to, if any, e.g. "claude_proj_01HX...". Absent when the session was removed from its project.

    - `created_at: optional string`

      When this activity occurred.

      format: date-time

    - `organization_id: optional string or null`

      Organization ID this activity is associated with

    - `organization_uuid: optional string or null`

      Organization UUID where the activity occurred. Null when the activity is not tied to an organization (for example, login and logout events or calls to the Compliance API).

  - `DesignProjectArtifactPublished object`

    A Claude Design project's content was published as a claude.ai artifact, making a snapshot of one of its files viewable outside the project's sharing settings.

    - `type: optional "design_project_artifact_published"`

      default: design_project_artifact_published

    - `actor: APIActor or UserActor or UnauthenticatedUserActor or 9 more`

      - `APIActor object`

        - `type: optional "api_actor"`

          default: api_actor

        - `api_key_id: string`

        - `ip_address: string`

        - `user_agent: string`

      - `UserActor object`

        - `type: optional "user_actor"`

          default: user_actor

        - `email_address: string`

          format: email

        - `ip_address: string`

        - `user_agent: string`

        - `user_id: string`

      - `UnauthenticatedUserActor object`

        - `type: optional "unauthenticated_user_actor"`

          default: unauthenticated_user_actor

        - `ip_address: string`

        - `user_agent: string`

        - `unauthenticated_email_address: optional string or null`

          format: email

      - `AnthropicActor object`

        - `type: optional "anthropic_actor"`

          default: anthropic_actor

        - `email_address: optional string or null`

          format: email

      - `SystemActor object`

        Automated background processing performed by Anthropic systems, acting
        without a user or customer credential.

        - `type: optional "system_actor"`

          default: system_actor

        - `service: optional string or null`

          Name of the automated process that performed the action, when known.

      - `AgentActor object`

        An agent acting under its own identity rather than a user's.

        - `type: optional "agent_actor"`

          default: agent_actor

        - `agent_id: string`

          The agent's ID, such as "cagt_01HX...".

      - `AdminAPIKeyActor object`

        - `type: optional "admin_api_key_actor"`

          default: admin_api_key_actor

        - `admin_api_key_id: string`

        - `ip_address: string`

        - `user_agent: string`

      - `ServiceAccountActor object`

        - `type: optional "service_account_actor"`

          default: service_account_actor

        - `ip_address: string`

        - `service_account_id: string`

        - `user_agent: string`

      - `ScimDirectorySyncActor object`

        - `type: optional "scim_directory_sync_actor"`

          default: scim_directory_sync_actor

        - `directory_id: string`

        - `workos_event_id: string`

        - `idp_connection_type: optional string or null`

      - `FederatedIdentityActor object`

        A federated external workload authenticated via a verified OIDC token.

        Carries the verified issuer, subject, and audience claims from the
        presented JWT.

        - `type: optional "federated_identity_actor"`

          default: federated_identity_actor

        - `issuer: string`

        - `subject: string`

        - `audience: optional array of string`

        - `ip_address: optional string or null`

        - `user_agent: optional string or null`

      - `FederatedActor object`

        An external identity asserted by a trusted provider — a cloud-provider
        gateway or a customer-registered federation issuer — acting without an
        Anthropic-provisioned account or service account.

        - `type: optional "federated_actor"`

          default: federated_actor

        - `provider: Aws or Azure or Gcp or Oidc`

          - `Aws object`

            Asserting party: the AWS account the organization is bound to.

            - `type: optional "aws"`

              default: aws

            - `account_id: string`

            - `signed_principal: string`

              The AWS-signed ARN of the IAM principal that requested the token.

          - `Azure object`

            Asserting party: the Azure subscription the organization is bound to.

            - `type: optional "azure"`

              default: azure

            - `subscription_id: string`

          - `Gcp object`

            Asserting party: the GCP project the organization is bound to.

            - `type: optional "gcp"`

              default: gcp

            - `project_number: string`

          - `Oidc object`

            Asserting party: a customer-registered OIDC federation issuer.

            - `type: optional "oidc"`

              default: oidc

            - `issuer: optional string or null`

              The federation issuer's URL. Null when the presented credential failed verification.

        - `ip_address: optional string or null`

        - `subject: optional string or null`

          The provider's verified identifier for the caller; its form depends on the provider.

        - `user_agent: optional string or null`

      - `AttestedDeviceActor object`

        An attested mobile device authenticated via Apple App Attest.

        - `type: optional "attested_device_actor"`

          default: attested_device_actor

        - `external_client_id: string`

        - `kid_hash: string`

        - `ip_address: optional string or null`

        - `user_agent: optional string or null`

    - `design_project_id: string`

      The Design project whose content was published, e.g. "design_proj_01HX...".

    - `id: optional string`

      Unique identifier for the activity e.g. 'activity_abcd1234'

    - `created_at: optional string`

      When this activity occurred.

      format: date-time

    - `design_systems_migration_id: optional string or null`

      The migration run that published the artifact, e.g. "dsmg_01HX...". The actor is then the member who started the run, who need not be the project's owner. Omitted when no migration run published the artifact.

    - `is_public: optional boolean or null`

      True when the published artifact is publicly viewable after this call (anyone with the link). False when it is not — by default, a newly published artifact is visible only to the person who published it.

    - `organization_id: optional string or null`

      Organization ID this activity is associated with

    - `organization_uuid: optional string or null`

      Organization UUID where the activity occurred. Null when the activity is not tied to an organization (for example, login and logout events or calls to the Compliance API).

    - `project_type: optional string or null`

      The project's type: "project", "template", or "design_system".

  - `DesignProjectCreated object`

    A Claude Design project was created.

    - `type: optional "design_project_created"`

      default: design_project_created

    - `actor: APIActor or UserActor or UnauthenticatedUserActor or 9 more`

      - `APIActor object`

        - `type: optional "api_actor"`

          default: api_actor

        - `api_key_id: string`

        - `ip_address: string`

        - `user_agent: string`

      - `UserActor object`

        - `type: optional "user_actor"`

          default: user_actor

        - `email_address: string`

          format: email

        - `ip_address: string`

        - `user_agent: string`

        - `user_id: string`

      - `UnauthenticatedUserActor object`

        - `type: optional "unauthenticated_user_actor"`

          default: unauthenticated_user_actor

        - `ip_address: string`

        - `user_agent: string`

        - `unauthenticated_email_address: optional string or null`

          format: email

      - `AnthropicActor object`

        - `type: optional "anthropic_actor"`

          default: anthropic_actor

        - `email_address: optional string or null`

          format: email

      - `SystemActor object`

        Automated background processing performed by Anthropic systems, acting
        without a user or customer credential.

        - `type: optional "system_actor"`

          default: system_actor

        - `service: optional string or null`

          Name of the automated process that performed the action, when known.

      - `AgentActor object`

        An agent acting under its own identity rather than a user's.

        - `type: optional "agent_actor"`

          default: agent_actor

        - `agent_id: string`

          The agent's ID, such as "cagt_01HX...".

      - `AdminAPIKeyActor object`

        - `type: optional "admin_api_key_actor"`

          default: admin_api_key_actor

        - `admin_api_key_id: string`

        - `ip_address: string`

        - `user_agent: string`

      - `ServiceAccountActor object`

        - `type: optional "service_account_actor"`

          default: service_account_actor

        - `ip_address: string`

        - `service_account_id: string`

        - `user_agent: string`

      - `ScimDirectorySyncActor object`

        - `type: optional "scim_directory_sync_actor"`

          default: scim_directory_sync_actor

        - `directory_id: string`

        - `workos_event_id: string`

        - `idp_connection_type: optional string or null`

      - `FederatedIdentityActor object`

        A federated external workload authenticated via a verified OIDC token.

        Carries the verified issuer, subject, and audience claims from the
        presented JWT.

        - `type: optional "federated_identity_actor"`

          default: federated_identity_actor

        - `issuer: string`

        - `subject: string`

        - `audience: optional array of string`

        - `ip_address: optional string or null`

        - `user_agent: optional string or null`

      - `FederatedActor object`

        An external identity asserted by a trusted provider — a cloud-provider
        gateway or a customer-registered federation issuer — acting without an
        Anthropic-provisioned account or service account.

        - `type: optional "federated_actor"`

          default: federated_actor

        - `provider: Aws or Azure or Gcp or Oidc`

          - `Aws object`

            Asserting party: the AWS account the organization is bound to.

            - `type: optional "aws"`

              default: aws

            - `account_id: string`

            - `signed_principal: string`

              The AWS-signed ARN of the IAM principal that requested the token.

          - `Azure object`

            Asserting party: the Azure subscription the organization is bound to.

            - `type: optional "azure"`

              default: azure

            - `subscription_id: string`

          - `Gcp object`

            Asserting party: the GCP project the organization is bound to.

            - `type: optional "gcp"`

              default: gcp

            - `project_number: string`

          - `Oidc object`

            Asserting party: a customer-registered OIDC federation issuer.

            - `type: optional "oidc"`

              default: oidc

            - `issuer: optional string or null`

              The federation issuer's URL. Null when the presented credential failed verification.

        - `ip_address: optional string or null`

        - `subject: optional string or null`

          The provider's verified identifier for the caller; its form depends on the provider.

        - `user_agent: optional string or null`

      - `AttestedDeviceActor object`

        An attested mobile device authenticated via Apple App Attest.

        - `type: optional "attested_device_actor"`

          default: attested_device_actor

        - `external_client_id: string`

        - `kid_hash: string`

        - `ip_address: optional string or null`

        - `user_agent: optional string or null`

    - `creation_method: string`

      How the project was created: "direct", "duplicate", "remix", or "template_from_project".

    - `design_project_id: string`

      The Design project that was created, e.g. "design_proj_01HX...".

    - `id: optional string`

      Unique identifier for the activity e.g. 'activity_abcd1234'

    - `created_at: optional string`

      When this activity occurred.

      format: date-time

    - `organization_id: optional string or null`

      Organization ID this activity is associated with

    - `organization_uuid: optional string or null`

      Organization UUID where the activity occurred. Null when the activity is not tied to an organization (for example, login and logout events or calls to the Compliance API).

    - `project_type: optional string or null`

      The project type: "project", "template", or "design_system".

    - `source_project_id: optional string or null`

      The source project this was created from, when created via duplicate, remix, or template-from-project. Unset for direct creation.

  - `DesignProjectDeleted object`

    A Claude Design project was deleted.

    - `type: optional "design_project_deleted"`

      default: design_project_deleted

    - `actor: APIActor or UserActor or UnauthenticatedUserActor or 9 more`

      - `APIActor object`

        - `type: optional "api_actor"`

          default: api_actor

        - `api_key_id: string`

        - `ip_address: string`

        - `user_agent: string`

      - `UserActor object`

        - `type: optional "user_actor"`

          default: user_actor

        - `email_address: string`

          format: email

        - `ip_address: string`

        - `user_agent: string`

        - `user_id: string`

      - `UnauthenticatedUserActor object`

        - `type: optional "unauthenticated_user_actor"`

          default: unauthenticated_user_actor

        - `ip_address: string`

        - `user_agent: string`

        - `unauthenticated_email_address: optional string or null`

          format: email

      - `AnthropicActor object`

        - `type: optional "anthropic_actor"`

          default: anthropic_actor

        - `email_address: optional string or null`

          format: email

      - `SystemActor object`

        Automated background processing performed by Anthropic systems, acting
        without a user or customer credential.

        - `type: optional "system_actor"`

          default: system_actor

        - `service: optional string or null`

          Name of the automated process that performed the action, when known.

      - `AgentActor object`

        An agent acting under its own identity rather than a user's.

        - `type: optional "agent_actor"`

          default: agent_actor

        - `agent_id: string`

          The agent's ID, such as "cagt_01HX...".

      - `AdminAPIKeyActor object`

        - `type: optional "admin_api_key_actor"`

          default: admin_api_key_actor

        - `admin_api_key_id: string`

        - `ip_address: string`

        - `user_agent: string`

      - `ServiceAccountActor object`

        - `type: optional "service_account_actor"`

          default: service_account_actor

        - `ip_address: string`

        - `service_account_id: string`

        - `user_agent: string`

      - `ScimDirectorySyncActor object`

        - `type: optional "scim_directory_sync_actor"`

          default: scim_directory_sync_actor

        - `directory_id: string`

        - `workos_event_id: string`

        - `idp_connection_type: optional string or null`

      - `FederatedIdentityActor object`

        A federated external workload authenticated via a verified OIDC token.

        Carries the verified issuer, subject, and audience claims from the
        presented JWT.

        - `type: optional "federated_identity_actor"`

          default: federated_identity_actor

        - `issuer: string`

        - `subject: string`

        - `audience: optional array of string`

        - `ip_address: optional string or null`

        - `user_agent: optional string or null`

      - `FederatedActor object`

        An external identity asserted by a trusted provider — a cloud-provider
        gateway or a customer-registered federation issuer — acting without an
        Anthropic-provisioned account or service account.

        - `type: optional "federated_actor"`

          default: federated_actor

        - `provider: Aws or Azure or Gcp or Oidc`

          - `Aws object`

            Asserting party: the AWS account the organization is bound to.

            - `type: optional "aws"`

              default: aws

            - `account_id: string`

            - `signed_principal: string`

              The AWS-signed ARN of the IAM principal that requested the token.

          - `Azure object`

            Asserting party: the Azure subscription the organization is bound to.

            - `type: optional "azure"`

              default: azure

            - `subscription_id: string`

          - `Gcp object`

            Asserting party: the GCP project the organization is bound to.

            - `type: optional "gcp"`

              default: gcp

            - `project_number: string`

          - `Oidc object`

            Asserting party: a customer-registered OIDC federation issuer.

            - `type: optional "oidc"`

              default: oidc

            - `issuer: optional string or null`

              The federation issuer's URL. Null when the presented credential failed verification.

        - `ip_address: optional string or null`

        - `subject: optional string or null`

          The provider's verified identifier for the caller; its form depends on the provider.

        - `user_agent: optional string or null`

      - `AttestedDeviceActor object`

        An attested mobile device authenticated via Apple App Attest.

        - `type: optional "attested_device_actor"`

          default: attested_device_actor

        - `external_client_id: string`

        - `kid_hash: string`

        - `ip_address: optional string or null`

        - `user_agent: optional string or null`

    - `design_project_id: string`

      The Design project that was deleted, e.g. "design_proj_01HX...".

    - `id: optional string`

      Unique identifier for the activity e.g. 'activity_abcd1234'

    - `created_at: optional string`

      When this activity occurred.

      format: date-time

    - `organization_id: optional string or null`

      Organization ID this activity is associated with

    - `organization_uuid: optional string or null`

      Organization UUID where the activity occurred. Null when the activity is not tied to an organization (for example, login and logout events or calls to the Compliance API).

  - `DesignProjectMemberAdded object`

    A member was granted access to a Claude Design project.

    - `type: optional "design_project_member_added"`

      default: design_project_member_added

    - `actor: APIActor or UserActor or UnauthenticatedUserActor or 9 more`

      - `APIActor object`

        - `type: optional "api_actor"`

          default: api_actor

        - `api_key_id: string`

        - `ip_address: string`

        - `user_agent: string`

      - `UserActor object`

        - `type: optional "user_actor"`

          default: user_actor

        - `email_address: string`

          format: email

        - `ip_address: string`

        - `user_agent: string`

        - `user_id: string`

      - `UnauthenticatedUserActor object`

        - `type: optional "unauthenticated_user_actor"`

          default: unauthenticated_user_actor

        - `ip_address: string`

        - `user_agent: string`

        - `unauthenticated_email_address: optional string or null`

          format: email

      - `AnthropicActor object`

        - `type: optional "anthropic_actor"`

          default: anthropic_actor

        - `email_address: optional string or null`

          format: email

      - `SystemActor object`

        Automated background processing performed by Anthropic systems, acting
        without a user or customer credential.

        - `type: optional "system_actor"`

          default: system_actor

        - `service: optional string or null`

          Name of the automated process that performed the action, when known.

      - `AgentActor object`

        An agent acting under its own identity rather than a user's.

        - `type: optional "agent_actor"`

          default: agent_actor

        - `agent_id: string`

          The agent's ID, such as "cagt_01HX...".

      - `AdminAPIKeyActor object`

        - `type: optional "admin_api_key_actor"`

          default: admin_api_key_actor

        - `admin_api_key_id: string`

        - `ip_address: string`

        - `user_agent: string`

      - `ServiceAccountActor object`

        - `type: optional "service_account_actor"`

          default: service_account_actor

        - `ip_address: string`

        - `service_account_id: string`

        - `user_agent: string`

      - `ScimDirectorySyncActor object`

        - `type: optional "scim_directory_sync_actor"`

          default: scim_directory_sync_actor

        - `directory_id: string`

        - `workos_event_id: string`

        - `idp_connection_type: optional string or null`

      - `FederatedIdentityActor object`

        A federated external workload authenticated via a verified OIDC token.

        Carries the verified issuer, subject, and audience claims from the
        presented JWT.

        - `type: optional "federated_identity_actor"`

          default: federated_identity_actor

        - `issuer: string`

        - `subject: string`

        - `audience: optional array of string`

        - `ip_address: optional string or null`

        - `user_agent: optional string or null`

      - `FederatedActor object`

        An external identity asserted by a trusted provider — a cloud-provider
        gateway or a customer-registered federation issuer — acting without an
        Anthropic-provisioned account or service account.

        - `type: optional "federated_actor"`

          default: federated_actor

        - `provider: Aws or Azure or Gcp or Oidc`

          - `Aws object`

            Asserting party: the AWS account the organization is bound to.

            - `type: optional "aws"`

              default: aws

            - `account_id: string`

            - `signed_principal: string`

              The AWS-signed ARN of the IAM principal that requested the token.

          - `Azure object`

            Asserting party: the Azure subscription the organization is bound to.

            - `type: optional "azure"`

              default: azure

            - `subscription_id: string`

          - `Gcp object`

            Asserting party: the GCP project the organization is bound to.

            - `type: optional "gcp"`

              default: gcp

            - `project_number: string`

          - `Oidc object`

            Asserting party: a customer-registered OIDC federation issuer.

            - `type: optional "oidc"`

              default: oidc

            - `issuer: optional string or null`

              The federation issuer's URL. Null when the presented credential failed verification.

        - `ip_address: optional string or null`

        - `subject: optional string or null`

          The provider's verified identifier for the caller; its form depends on the provider.

        - `user_agent: optional string or null`

      - `AttestedDeviceActor object`

        An attested mobile device authenticated via Apple App Attest.

        - `type: optional "attested_device_actor"`

          default: attested_device_actor

        - `external_client_id: string`

        - `kid_hash: string`

        - `ip_address: optional string or null`

        - `user_agent: optional string or null`

    - `design_project_id: string`

      The Design project the member was added to, e.g. "design_proj_01HX...".

    - `principal_id: string`

      The member's identifier: a tagged user ID (e.g. "user_01HX...") for "account", the group's identifier for "compartment", or the service's identifier for "trusted_service".

    - `principal_type: string`

      The kind of member that was added: "account" (a user), "compartment" (a named access group), or "trusted_service" (an authorized agent).

    - `role: string`

      The role the member was granted: "viewer", "commenter", or "editor". Access-group ("compartment") members are always view-only.

    - `id: optional string`

      Unique identifier for the activity e.g. 'activity_abcd1234'

    - `created_at: optional string`

      When this activity occurred.

      format: date-time

    - `organization_id: optional string or null`

      Organization ID this activity is associated with

    - `organization_uuid: optional string or null`

      Organization UUID where the activity occurred. Null when the activity is not tied to an organization (for example, login and logout events or calls to the Compliance API).

    - `project_type: optional string or null`

      The project's type: "project", "template", or "design_system".

  - `DesignProjectMemberRemoved object`

    A member's access to a Claude Design project was revoked.

    - `type: optional "design_project_member_removed"`

      default: design_project_member_removed

    - `actor: APIActor or UserActor or UnauthenticatedUserActor or 9 more`

      - `APIActor object`

        - `type: optional "api_actor"`

          default: api_actor

        - `api_key_id: string`

        - `ip_address: string`

        - `user_agent: string`

      - `UserActor object`

        - `type: optional "user_actor"`

          default: user_actor

        - `email_address: string`

          format: email

        - `ip_address: string`

        - `user_agent: string`

        - `user_id: string`

      - `UnauthenticatedUserActor object`

        - `type: optional "unauthenticated_user_actor"`

          default: unauthenticated_user_actor

        - `ip_address: string`

        - `user_agent: string`

        - `unauthenticated_email_address: optional string or null`

          format: email

      - `AnthropicActor object`

        - `type: optional "anthropic_actor"`

          default: anthropic_actor

        - `email_address: optional string or null`

          format: email

      - `SystemActor object`

        Automated background processing performed by Anthropic systems, acting
        without a user or customer credential.

        - `type: optional "system_actor"`

          default: system_actor

        - `service: optional string or null`

          Name of the automated process that performed the action, when known.

      - `AgentActor object`

        An agent acting under its own identity rather than a user's.

        - `type: optional "agent_actor"`

          default: agent_actor

        - `agent_id: string`

          The agent's ID, such as "cagt_01HX...".

      - `AdminAPIKeyActor object`

        - `type: optional "admin_api_key_actor"`

          default: admin_api_key_actor

        - `admin_api_key_id: string`

        - `ip_address: string`

        - `user_agent: string`

      - `ServiceAccountActor object`

        - `type: optional "service_account_actor"`

          default: service_account_actor

        - `ip_address: string`

        - `service_account_id: string`

        - `user_agent: string`

      - `ScimDirectorySyncActor object`

        - `type: optional "scim_directory_sync_actor"`

          default: scim_directory_sync_actor

        - `directory_id: string`

        - `workos_event_id: string`

        - `idp_connection_type: optional string or null`

      - `FederatedIdentityActor object`

        A federated external workload authenticated via a verified OIDC token.

        Carries the verified issuer, subject, and audience claims from the
        presented JWT.

        - `type: optional "federated_identity_actor"`

          default: federated_identity_actor

        - `issuer: string`

        - `subject: string`

        - `audience: optional array of string`

        - `ip_address: optional string or null`

        - `user_agent: optional string or null`

      - `FederatedActor object`

        An external identity asserted by a trusted provider — a cloud-provider
        gateway or a customer-registered federation issuer — acting without an
        Anthropic-provisioned account or service account.

        - `type: optional "federated_actor"`

          default: federated_actor

        - `provider: Aws or Azure or Gcp or Oidc`

          - `Aws object`

            Asserting party: the AWS account the organization is bound to.

            - `type: optional "aws"`

              default: aws

            - `account_id: string`

            - `signed_principal: string`

              The AWS-signed ARN of the IAM principal that requested the token.

          - `Azure object`

            Asserting party: the Azure subscription the organization is bound to.

            - `type: optional "azure"`

              default: azure

            - `subscription_id: string`

          - `Gcp object`

            Asserting party: the GCP project the organization is bound to.

            - `type: optional "gcp"`

              default: gcp

            - `project_number: string`

          - `Oidc object`

            Asserting party: a customer-registered OIDC federation issuer.

            - `type: optional "oidc"`

              default: oidc

            - `issuer: optional string or null`

              The federation issuer's URL. Null when the presented credential failed verification.

        - `ip_address: optional string or null`

        - `subject: optional string or null`

          The provider's verified identifier for the caller; its form depends on the provider.

        - `user_agent: optional string or null`

      - `AttestedDeviceActor object`

        An attested mobile device authenticated via Apple App Attest.

        - `type: optional "attested_device_actor"`

          default: attested_device_actor

        - `external_client_id: string`

        - `kid_hash: string`

        - `ip_address: optional string or null`

        - `user_agent: optional string or null`

    - `design_project_id: string`

      The Design project the member was removed from, e.g. "design_proj_01HX...".

    - `principal_id: string`

      The member's identifier: a tagged user ID (e.g. "user_01HX...") for "account", the group's identifier for "compartment", or the service's identifier for "trusted_service".

    - `principal_type: string`

      The kind of member that was removed: "account" (a user), "compartment" (a named access group), or "trusted_service" (an authorized agent).

    - `id: optional string`

      Unique identifier for the activity e.g. 'activity_abcd1234'

    - `created_at: optional string`

      When this activity occurred.

      format: date-time

    - `organization_id: optional string or null`

      Organization ID this activity is associated with

    - `organization_uuid: optional string or null`

      Organization UUID where the activity occurred. Null when the activity is not tied to an organization (for example, login and logout events or calls to the Compliance API).

    - `project_type: optional string or null`

      The project's type: "project", "template", or "design_system".

  - `DesignProjectMemberRoleUpdated object`

    A Claude Design project member's role was changed.

    - `type: optional "design_project_member_role_updated"`

      default: design_project_member_role_updated

    - `actor: APIActor or UserActor or UnauthenticatedUserActor or 9 more`

      - `APIActor object`

        - `type: optional "api_actor"`

          default: api_actor

        - `api_key_id: string`

        - `ip_address: string`

        - `user_agent: string`

      - `UserActor object`

        - `type: optional "user_actor"`

          default: user_actor

        - `email_address: string`

          format: email

        - `ip_address: string`

        - `user_agent: string`

        - `user_id: string`

      - `UnauthenticatedUserActor object`

        - `type: optional "unauthenticated_user_actor"`

          default: unauthenticated_user_actor

        - `ip_address: string`

        - `user_agent: string`

        - `unauthenticated_email_address: optional string or null`

          format: email

      - `AnthropicActor object`

        - `type: optional "anthropic_actor"`

          default: anthropic_actor

        - `email_address: optional string or null`

          format: email

      - `SystemActor object`

        Automated background processing performed by Anthropic systems, acting
        without a user or customer credential.

        - `type: optional "system_actor"`

          default: system_actor

        - `service: optional string or null`

          Name of the automated process that performed the action, when known.

      - `AgentActor object`

        An agent acting under its own identity rather than a user's.

        - `type: optional "agent_actor"`

          default: agent_actor

        - `agent_id: string`

          The agent's ID, such as "cagt_01HX...".

      - `AdminAPIKeyActor object`

        - `type: optional "admin_api_key_actor"`

          default: admin_api_key_actor

        - `admin_api_key_id: string`

        - `ip_address: string`

        - `user_agent: string`

      - `ServiceAccountActor object`

        - `type: optional "service_account_actor"`

          default: service_account_actor

        - `ip_address: string`

        - `service_account_id: string`

        - `user_agent: string`

      - `ScimDirectorySyncActor object`

        - `type: optional "scim_directory_sync_actor"`

          default: scim_directory_sync_actor

        - `directory_id: string`

        - `workos_event_id: string`

        - `idp_connection_type: optional string or null`

      - `FederatedIdentityActor object`

        A federated external workload authenticated via a verified OIDC token.

        Carries the verified issuer, subject, and audience claims from the
        presented JWT.

        - `type: optional "federated_identity_actor"`

          default: federated_identity_actor

        - `issuer: string`

        - `subject: string`

        - `audience: optional array of string`

        - `ip_address: optional string or null`

        - `user_agent: optional string or null`

      - `FederatedActor object`

        An external identity asserted by a trusted provider — a cloud-provider
        gateway or a customer-registered federation issuer — acting without an
        Anthropic-provisioned account or service account.

        - `type: optional "federated_actor"`

          default: federated_actor

        - `provider: Aws or Azure or Gcp or Oidc`

          - `Aws object`

            Asserting party: the AWS account the organization is bound to.

            - `type: optional "aws"`

              default: aws

            - `account_id: string`

            - `signed_principal: string`

              The AWS-signed ARN of the IAM principal that requested the token.

          - `Azure object`

            Asserting party: the Azure subscription the organization is bound to.

            - `type: optional "azure"`

              default: azure

            - `subscription_id: string`

          - `Gcp object`

            Asserting party: the GCP project the organization is bound to.

            - `type: optional "gcp"`

              default: gcp

            - `project_number: string`

          - `Oidc object`

            Asserting party: a customer-registered OIDC federation issuer.

            - `type: optional "oidc"`

              default: oidc

            - `issuer: optional string or null`

              The federation issuer's URL. Null when the presented credential failed verification.

        - `ip_address: optional string or null`

        - `subject: optional string or null`

          The provider's verified identifier for the caller; its form depends on the provider.

        - `user_agent: optional string or null`

      - `AttestedDeviceActor object`

        An attested mobile device authenticated via Apple App Attest.

        - `type: optional "attested_device_actor"`

          default: attested_device_actor

        - `external_client_id: string`

        - `kid_hash: string`

        - `ip_address: optional string or null`

        - `user_agent: optional string or null`

    - `design_project_id: string`

      The Design project the member belongs to, e.g. "design_proj_01HX...".

    - `principal_id: string`

      The member's identifier: a tagged user ID (e.g. "user_01HX...") for "account", the group's identifier for "compartment", or the service's identifier for "trusted_service".

    - `principal_type: string`

      The kind of member whose role was changed: "account" (a user), "compartment" (a named access group), or "trusted_service" (an authorized agent).

    - `role: string`

      The member's role after the change: "viewer", "commenter", or "editor".

    - `id: optional string`

      Unique identifier for the activity e.g. 'activity_abcd1234'

    - `created_at: optional string`

      When this activity occurred.

      format: date-time

    - `organization_id: optional string or null`

      Organization ID this activity is associated with

    - `organization_uuid: optional string or null`

      Organization UUID where the activity occurred. Null when the activity is not tied to an organization (for example, login and logout events or calls to the Compliance API).

    - `previous_role: optional string or null`

      The member's role before the change.

    - `project_type: optional string or null`

      The project's type: "project", "template", or "design_system".

  - `DesignProjectPublished object`

    A Claude Design template or design system was published, making it discoverable by everyone in its organization.

    - `type: optional "design_project_published"`

      default: design_project_published

    - `actor: APIActor or UserActor or UnauthenticatedUserActor or 9 more`

      - `APIActor object`

        - `type: optional "api_actor"`

          default: api_actor

        - `api_key_id: string`

        - `ip_address: string`

        - `user_agent: string`

      - `UserActor object`

        - `type: optional "user_actor"`

          default: user_actor

        - `email_address: string`

          format: email

        - `ip_address: string`

        - `user_agent: string`

        - `user_id: string`

      - `UnauthenticatedUserActor object`

        - `type: optional "unauthenticated_user_actor"`

          default: unauthenticated_user_actor

        - `ip_address: string`

        - `user_agent: string`

        - `unauthenticated_email_address: optional string or null`

          format: email

      - `AnthropicActor object`

        - `type: optional "anthropic_actor"`

          default: anthropic_actor

        - `email_address: optional string or null`

          format: email

      - `SystemActor object`

        Automated background processing performed by Anthropic systems, acting
        without a user or customer credential.

        - `type: optional "system_actor"`

          default: system_actor

        - `service: optional string or null`

          Name of the automated process that performed the action, when known.

      - `AgentActor object`

        An agent acting under its own identity rather than a user's.

        - `type: optional "agent_actor"`

          default: agent_actor

        - `agent_id: string`

          The agent's ID, such as "cagt_01HX...".

      - `AdminAPIKeyActor object`

        - `type: optional "admin_api_key_actor"`

          default: admin_api_key_actor

        - `admin_api_key_id: string`

        - `ip_address: string`

        - `user_agent: string`

      - `ServiceAccountActor object`

        - `type: optional "service_account_actor"`

          default: service_account_actor

        - `ip_address: string`

        - `service_account_id: string`

        - `user_agent: string`

      - `ScimDirectorySyncActor object`

        - `type: optional "scim_directory_sync_actor"`

          default: scim_directory_sync_actor

        - `directory_id: string`

        - `workos_event_id: string`

        - `idp_connection_type: optional string or null`

      - `FederatedIdentityActor object`

        A federated external workload authenticated via a verified OIDC token.

        Carries the verified issuer, subject, and audience claims from the
        presented JWT.

        - `type: optional "federated_identity_actor"`

          default: federated_identity_actor

        - `issuer: string`

        - `subject: string`

        - `audience: optional array of string`

        - `ip_address: optional string or null`

        - `user_agent: optional string or null`

      - `FederatedActor object`

        An external identity asserted by a trusted provider — a cloud-provider
        gateway or a customer-registered federation issuer — acting without an
        Anthropic-provisioned account or service account.

        - `type: optional "federated_actor"`

          default: federated_actor

        - `provider: Aws or Azure or Gcp or Oidc`

          - `Aws object`

            Asserting party: the AWS account the organization is bound to.

            - `type: optional "aws"`

              default: aws

            - `account_id: string`

            - `signed_principal: string`

              The AWS-signed ARN of the IAM principal that requested the token.

          - `Azure object`

            Asserting party: the Azure subscription the organization is bound to.

            - `type: optional "azure"`

              default: azure

            - `subscription_id: string`

          - `Gcp object`

            Asserting party: the GCP project the organization is bound to.

            - `type: optional "gcp"`

              default: gcp

            - `project_number: string`

          - `Oidc object`

            Asserting party: a customer-registered OIDC federation issuer.

            - `type: optional "oidc"`

              default: oidc

            - `issuer: optional string or null`

              The federation issuer's URL. Null when the presented credential failed verification.

        - `ip_address: optional string or null`

        - `subject: optional string or null`

          The provider's verified identifier for the caller; its form depends on the provider.

        - `user_agent: optional string or null`

      - `AttestedDeviceActor object`

        An attested mobile device authenticated via Apple App Attest.

        - `type: optional "attested_device_actor"`

          default: attested_device_actor

        - `external_client_id: string`

        - `kid_hash: string`

        - `ip_address: optional string or null`

        - `user_agent: optional string or null`

    - `design_project_id: string`

      The Design project that was published, e.g. "design_proj_01HX...".

    - `id: optional string`

      Unique identifier for the activity e.g. 'activity_abcd1234'

    - `created_at: optional string`

      When this activity occurred.

      format: date-time

    - `organization_id: optional string or null`

      Organization ID this activity is associated with

    - `organization_uuid: optional string or null`

      Organization UUID where the activity occurred. Null when the activity is not tied to an organization (for example, login and logout events or calls to the Compliance API).

    - `project_type: optional string or null`

      The project's type: "template" or "design_system".

  - `DesignProjectSharingUpdated object`

    A Claude Design project's link-sharing settings were changed — who the project's link works for, and what people opening it through the link may do. Access granted to individual members is reported separately (see design_project_member_added).

    - `type: optional "design_project_sharing_updated"`

      default: design_project_sharing_updated

    - `actor: APIActor or UserActor or UnauthenticatedUserActor or 9 more`

      - `APIActor object`

        - `type: optional "api_actor"`

          default: api_actor

        - `api_key_id: string`

        - `ip_address: string`

        - `user_agent: string`

      - `UserActor object`

        - `type: optional "user_actor"`

          default: user_actor

        - `email_address: string`

          format: email

        - `ip_address: string`

        - `user_agent: string`

        - `user_id: string`

      - `UnauthenticatedUserActor object`

        - `type: optional "unauthenticated_user_actor"`

          default: unauthenticated_user_actor

        - `ip_address: string`

        - `user_agent: string`

        - `unauthenticated_email_address: optional string or null`

          format: email

      - `AnthropicActor object`

        - `type: optional "anthropic_actor"`

          default: anthropic_actor

        - `email_address: optional string or null`

          format: email

      - `SystemActor object`

        Automated background processing performed by Anthropic systems, acting
        without a user or customer credential.

        - `type: optional "system_actor"`

          default: system_actor

        - `service: optional string or null`

          Name of the automated process that performed the action, when known.

      - `AgentActor object`

        An agent acting under its own identity rather than a user's.

        - `type: optional "agent_actor"`

          default: agent_actor

        - `agent_id: string`

          The agent's ID, such as "cagt_01HX...".

      - `AdminAPIKeyActor object`

        - `type: optional "admin_api_key_actor"`

          default: admin_api_key_actor

        - `admin_api_key_id: string`

        - `ip_address: string`

        - `user_agent: string`

      - `ServiceAccountActor object`

        - `type: optional "service_account_actor"`

          default: service_account_actor

        - `ip_address: string`

        - `service_account_id: string`

        - `user_agent: string`

      - `ScimDirectorySyncActor object`

        - `type: optional "scim_directory_sync_actor"`

          default: scim_directory_sync_actor

        - `directory_id: string`

        - `workos_event_id: string`

        - `idp_connection_type: optional string or null`

      - `FederatedIdentityActor object`

        A federated external workload authenticated via a verified OIDC token.

        Carries the verified issuer, subject, and audience claims from the
        presented JWT.

        - `type: optional "federated_identity_actor"`

          default: federated_identity_actor

        - `issuer: string`

        - `subject: string`

        - `audience: optional array of string`

        - `ip_address: optional string or null`

        - `user_agent: optional string or null`

      - `FederatedActor object`

        An external identity asserted by a trusted provider — a cloud-provider
        gateway or a customer-registered federation issuer — acting without an
        Anthropic-provisioned account or service account.

        - `type: optional "federated_actor"`

          default: federated_actor

        - `provider: Aws or Azure or Gcp or Oidc`

          - `Aws object`

            Asserting party: the AWS account the organization is bound to.

            - `type: optional "aws"`

              default: aws

            - `account_id: string`

            - `signed_principal: string`

              The AWS-signed ARN of the IAM principal that requested the token.

          - `Azure object`

            Asserting party: the Azure subscription the organization is bound to.

            - `type: optional "azure"`

              default: azure

            - `subscription_id: string`

          - `Gcp object`

            Asserting party: the GCP project the organization is bound to.

            - `type: optional "gcp"`

              default: gcp

            - `project_number: string`

          - `Oidc object`

            Asserting party: a customer-registered OIDC federation issuer.

            - `type: optional "oidc"`

              default: oidc

            - `issuer: optional string or null`

              The federation issuer's URL. Null when the presented credential failed verification.

        - `ip_address: optional string or null`

        - `subject: optional string or null`

          The provider's verified identifier for the caller; its form depends on the provider.

        - `user_agent: optional string or null`

      - `AttestedDeviceActor object`

        An attested mobile device authenticated via Apple App Attest.

        - `type: optional "attested_device_actor"`

          default: attested_device_actor

        - `external_client_id: string`

        - `kid_hash: string`

        - `ip_address: optional string or null`

        - `user_agent: optional string or null`

    - `design_project_id: string`

      The Design project whose sharing settings changed, e.g. "design_proj_01HX...".

    - `new_link_permission: string`

      What people opening the project through its link may do after the change: "view", "comment", or "edit".

    - `new_scope: string`

      Who the project link is set to work for after the change: "invited" (only the owner and individually invited members) or "org" (anyone in the project's organization, where the organization's own sharing settings allow org-wide visibility). This records the project's stored setting as changed by the actor; organization-level settings can further restrict who the link actually admits, and changes to those settings are not project events. Projects created before link sharing was restricted may also report a legacy "public" value.

    - `id: optional string`

      Unique identifier for the activity e.g. 'activity_abcd1234'

    - `created_at: optional string`

      When this activity occurred.

      format: date-time

    - `organization_id: optional string or null`

      Organization ID this activity is associated with

    - `organization_uuid: optional string or null`

      Organization UUID where the activity occurred. Null when the activity is not tied to an organization (for example, login and logout events or calls to the Compliance API).

    - `previous_link_permission: optional string or null`

      What people opening the project through its link could do before the change.

    - `previous_scope: optional string or null`

      Who the project link was set to work for before the change — the stored setting, with the same organization-level caveat as new_scope. May include the legacy "public" value.

    - `project_type: optional string or null`

      The project's type: "project", "template", or "design_system".

  - `DesignProjectStatementAccepted object`

    A member at a HIPAA organization chose to move Claude Design projects to claude.ai artifacts after being shown a statement about the move.

    - `type: optional "design_project_statement_accepted"`

      default: design_project_statement_accepted

    - `action: "move" or "unspecified"`

      What the member chose to do.

      - `"move"`

      - `"unspecified"`

    - `actor: APIActor or UserActor or UnauthenticatedUserActor or 9 more`

      - `APIActor object`

        - `type: optional "api_actor"`

          default: api_actor

        - `api_key_id: string`

        - `ip_address: string`

        - `user_agent: string`

      - `UserActor object`

        - `type: optional "user_actor"`

          default: user_actor

        - `email_address: string`

          format: email

        - `ip_address: string`

        - `user_agent: string`

        - `user_id: string`

      - `UnauthenticatedUserActor object`

        - `type: optional "unauthenticated_user_actor"`

          default: unauthenticated_user_actor

        - `ip_address: string`

        - `user_agent: string`

        - `unauthenticated_email_address: optional string or null`

          format: email

      - `AnthropicActor object`

        - `type: optional "anthropic_actor"`

          default: anthropic_actor

        - `email_address: optional string or null`

          format: email

      - `SystemActor object`

        Automated background processing performed by Anthropic systems, acting
        without a user or customer credential.

        - `type: optional "system_actor"`

          default: system_actor

        - `service: optional string or null`

          Name of the automated process that performed the action, when known.

      - `AgentActor object`

        An agent acting under its own identity rather than a user's.

        - `type: optional "agent_actor"`

          default: agent_actor

        - `agent_id: string`

          The agent's ID, such as "cagt_01HX...".

      - `AdminAPIKeyActor object`

        - `type: optional "admin_api_key_actor"`

          default: admin_api_key_actor

        - `admin_api_key_id: string`

        - `ip_address: string`

        - `user_agent: string`

      - `ServiceAccountActor object`

        - `type: optional "service_account_actor"`

          default: service_account_actor

        - `ip_address: string`

        - `service_account_id: string`

        - `user_agent: string`

      - `ScimDirectorySyncActor object`

        - `type: optional "scim_directory_sync_actor"`

          default: scim_directory_sync_actor

        - `directory_id: string`

        - `workos_event_id: string`

        - `idp_connection_type: optional string or null`

      - `FederatedIdentityActor object`

        A federated external workload authenticated via a verified OIDC token.

        Carries the verified issuer, subject, and audience claims from the
        presented JWT.

        - `type: optional "federated_identity_actor"`

          default: federated_identity_actor

        - `issuer: string`

        - `subject: string`

        - `audience: optional array of string`

        - `ip_address: optional string or null`

        - `user_agent: optional string or null`

      - `FederatedActor object`

        An external identity asserted by a trusted provider — a cloud-provider
        gateway or a customer-registered federation issuer — acting without an
        Anthropic-provisioned account or service account.

        - `type: optional "federated_actor"`

          default: federated_actor

        - `provider: Aws or Azure or Gcp or Oidc`

          - `Aws object`

            Asserting party: the AWS account the organization is bound to.

            - `type: optional "aws"`

              default: aws

            - `account_id: string`

            - `signed_principal: string`

              The AWS-signed ARN of the IAM principal that requested the token.

          - `Azure object`

            Asserting party: the Azure subscription the organization is bound to.

            - `type: optional "azure"`

              default: azure

            - `subscription_id: string`

          - `Gcp object`

            Asserting party: the GCP project the organization is bound to.

            - `type: optional "gcp"`

              default: gcp

            - `project_number: string`

          - `Oidc object`

            Asserting party: a customer-registered OIDC federation issuer.

            - `type: optional "oidc"`

              default: oidc

            - `issuer: optional string or null`

              The federation issuer's URL. Null when the presented credential failed verification.

        - `ip_address: optional string or null`

        - `subject: optional string or null`

          The provider's verified identifier for the caller; its form depends on the provider.

        - `user_agent: optional string or null`

      - `AttestedDeviceActor object`

        An attested mobile device authenticated via Apple App Attest.

        - `type: optional "attested_device_actor"`

          default: attested_device_actor

        - `external_client_id: string`

        - `kid_hash: string`

        - `ip_address: optional string or null`

        - `user_agent: optional string or null`

    - `statement_id: string`

      Which statement it was, e.g. "one-2026-11". New wording gets a new value.

    - `id: optional string`

      Unique identifier for the activity e.g. 'activity_abcd1234'

    - `created_at: optional string`

      When this activity occurred.

      format: date-time

    - `design_project_id: optional string or null`

      The project, where the member moved one project, e.g. "design_proj_01HX...". Absent otherwise.

    - `design_systems_migration_id: optional string or null`

      The migration the member started or joined, as named by its design_systems_migration_started activity, e.g. "dsmg_01HX...". A migration that never began has no such activity. Absent otherwise.

    - `organization_id: optional string or null`

      Organization ID this activity is associated with

    - `organization_uuid: optional string or null`

      Organization UUID where the activity occurred. Null when the activity is not tied to an organization (for example, login and logout events or calls to the Compliance API).

    - `project_count: optional number or null`

      How many projects were on the migration's list when the member made that choice. Their page may have shown more. Absent where there was no list.

  - `DesignProjectUnpublished object`

    A Claude Design template or design system was unpublished, removing it from its organization's shared gallery.

    - `type: optional "design_project_unpublished"`

      default: design_project_unpublished

    - `actor: APIActor or UserActor or UnauthenticatedUserActor or 9 more`

      - `APIActor object`

        - `type: optional "api_actor"`

          default: api_actor

        - `api_key_id: string`

        - `ip_address: string`

        - `user_agent: string`

      - `UserActor object`

        - `type: optional "user_actor"`

          default: user_actor

        - `email_address: string`

          format: email

        - `ip_address: string`

        - `user_agent: string`

        - `user_id: string`

      - `UnauthenticatedUserActor object`

        - `type: optional "unauthenticated_user_actor"`

          default: unauthenticated_user_actor

        - `ip_address: string`

        - `user_agent: string`

        - `unauthenticated_email_address: optional string or null`

          format: email

      - `AnthropicActor object`

        - `type: optional "anthropic_actor"`

          default: anthropic_actor

        - `email_address: optional string or null`

          format: email

      - `SystemActor object`

        Automated background processing performed by Anthropic systems, acting
        without a user or customer credential.

        - `type: optional "system_actor"`

          default: system_actor

        - `service: optional string or null`

          Name of the automated process that performed the action, when known.

      - `AgentActor object`

        An agent acting under its own identity rather than a user's.

        - `type: optional "agent_actor"`

          default: agent_actor

        - `agent_id: string`

          The agent's ID, such as "cagt_01HX...".

      - `AdminAPIKeyActor object`

        - `type: optional "admin_api_key_actor"`

          default: admin_api_key_actor

        - `admin_api_key_id: string`

        - `ip_address: string`

        - `user_agent: string`

      - `ServiceAccountActor object`

        - `type: optional "service_account_actor"`

          default: service_account_actor

        - `ip_address: string`

        - `service_account_id: string`

        - `user_agent: string`

      - `ScimDirectorySyncActor object`

        - `type: optional "scim_directory_sync_actor"`

          default: scim_directory_sync_actor

        - `directory_id: string`

        - `workos_event_id: string`

        - `idp_connection_type: optional string or null`

      - `FederatedIdentityActor object`

        A federated external workload authenticated via a verified OIDC token.

        Carries the verified issuer, subject, and audience claims from the
        presented JWT.

        - `type: optional "federated_identity_actor"`

          default: federated_identity_actor

        - `issuer: string`

        - `subject: string`

        - `audience: optional array of string`

        - `ip_address: optional string or null`

        - `user_agent: optional string or null`

      - `FederatedActor object`

        An external identity asserted by a trusted provider — a cloud-provider
        gateway or a customer-registered federation issuer — acting without an
        Anthropic-provisioned account or service account.

        - `type: optional "federated_actor"`

          default: federated_actor

        - `provider: Aws or Azure or Gcp or Oidc`

          - `Aws object`

            Asserting party: the AWS account the organization is bound to.

            - `type: optional "aws"`

              default: aws

            - `account_id: string`

            - `signed_principal: string`

              The AWS-signed ARN of the IAM principal that requested the token.

          - `Azure object`

            Asserting party: the Azure subscription the organization is bound to.

            - `type: optional "azure"`

              default: azure

            - `subscription_id: string`

          - `Gcp object`

            Asserting party: the GCP project the organization is bound to.

            - `type: optional "gcp"`

              default: gcp

            - `project_number: string`

          - `Oidc object`

            Asserting party: a customer-registered OIDC federation issuer.

            - `type: optional "oidc"`

              default: oidc

            - `issuer: optional string or null`

              The federation issuer's URL. Null when the presented credential failed verification.

        - `ip_address: optional string or null`

        - `subject: optional string or null`

          The provider's verified identifier for the caller; its form depends on the provider.

        - `user_agent: optional string or null`

      - `AttestedDeviceActor object`

        An attested mobile device authenticated via Apple App Attest.

        - `type: optional "attested_device_actor"`

          default: attested_device_actor

        - `external_client_id: string`

        - `kid_hash: string`

        - `ip_address: optional string or null`

        - `user_agent: optional string or null`

    - `design_project_id: string`

      The Design project that was unpublished, e.g. "design_proj_01HX...".

    - `id: optional string`

      Unique identifier for the activity e.g. 'activity_abcd1234'

    - `created_at: optional string`

      When this activity occurred.

      format: date-time

    - `organization_id: optional string or null`

      Organization ID this activity is associated with

    - `organization_uuid: optional string or null`

      Organization UUID where the activity occurred. Null when the activity is not tied to an organization (for example, login and logout events or calls to the Compliance API).

    - `project_type: optional string or null`

      The project's type: "template" or "design_system".

  - `DesignProjectUpdated object`

    A Claude Design project's metadata was updated.

    - `type: optional "design_project_updated"`

      default: design_project_updated

    - `actor: APIActor or UserActor or UnauthenticatedUserActor or 9 more`

      - `APIActor object`

        - `type: optional "api_actor"`

          default: api_actor

        - `api_key_id: string`

        - `ip_address: string`

        - `user_agent: string`

      - `UserActor object`

        - `type: optional "user_actor"`

          default: user_actor

        - `email_address: string`

          format: email

        - `ip_address: string`

        - `user_agent: string`

        - `user_id: string`

      - `UnauthenticatedUserActor object`

        - `type: optional "unauthenticated_user_actor"`

          default: unauthenticated_user_actor

        - `ip_address: string`

        - `user_agent: string`

        - `unauthenticated_email_address: optional string or null`

          format: email

      - `AnthropicActor object`

        - `type: optional "anthropic_actor"`

          default: anthropic_actor

        - `email_address: optional string or null`

          format: email

      - `SystemActor object`

        Automated background processing performed by Anthropic systems, acting
        without a user or customer credential.

        - `type: optional "system_actor"`

          default: system_actor

        - `service: optional string or null`

          Name of the automated process that performed the action, when known.

      - `AgentActor object`

        An agent acting under its own identity rather than a user's.

        - `type: optional "agent_actor"`

          default: agent_actor

        - `agent_id: string`

          The agent's ID, such as "cagt_01HX...".

      - `AdminAPIKeyActor object`

        - `type: optional "admin_api_key_actor"`

          default: admin_api_key_actor

        - `admin_api_key_id: string`

        - `ip_address: string`

        - `user_agent: string`

      - `ServiceAccountActor object`

        - `type: optional "service_account_actor"`

          default: service_account_actor

        - `ip_address: string`

        - `service_account_id: string`

        - `user_agent: string`

      - `ScimDirectorySyncActor object`

        - `type: optional "scim_directory_sync_actor"`

          default: scim_directory_sync_actor

        - `directory_id: string`

        - `workos_event_id: string`

        - `idp_connection_type: optional string or null`

      - `FederatedIdentityActor object`

        A federated external workload authenticated via a verified OIDC token.

        Carries the verified issuer, subject, and audience claims from the
        presented JWT.

        - `type: optional "federated_identity_actor"`

          default: federated_identity_actor

        - `issuer: string`

        - `subject: string`

        - `audience: optional array of string`

        - `ip_address: optional string or null`

        - `user_agent: optional string or null`

      - `FederatedActor object`

        An external identity asserted by a trusted provider — a cloud-provider
        gateway or a customer-registered federation issuer — acting without an
        Anthropic-provisioned account or service account.

        - `type: optional "federated_actor"`

          default: federated_actor

        - `provider: Aws or Azure or Gcp or Oidc`

          - `Aws object`

            Asserting party: the AWS account the organization is bound to.

            - `type: optional "aws"`

              default: aws

            - `account_id: string`

            - `signed_principal: string`

              The AWS-signed ARN of the IAM principal that requested the token.

          - `Azure object`

            Asserting party: the Azure subscription the organization is bound to.

            - `type: optional "azure"`

              default: azure

            - `subscription_id: string`

          - `Gcp object`

            Asserting party: the GCP project the organization is bound to.

            - `type: optional "gcp"`

              default: gcp

            - `project_number: string`

          - `Oidc object`

            Asserting party: a customer-registered OIDC federation issuer.

            - `type: optional "oidc"`

              default: oidc

            - `issuer: optional string or null`

              The federation issuer's URL. Null when the presented credential failed verification.

        - `ip_address: optional string or null`

        - `subject: optional string or null`

          The provider's verified identifier for the caller; its form depends on the provider.

        - `user_agent: optional string or null`

      - `AttestedDeviceActor object`

        An attested mobile device authenticated via Apple App Attest.

        - `type: optional "attested_device_actor"`

          default: attested_device_actor

        - `external_client_id: string`

        - `kid_hash: string`

        - `ip_address: optional string or null`

        - `user_agent: optional string or null`

    - `design_project_id: string`

      The Design project that was updated, e.g. "design_proj_01HX...".

    - `id: optional string`

      Unique identifier for the activity e.g. 'activity_abcd1234'

    - `created_at: optional string`

      When this activity occurred.

      format: date-time

    - `organization_id: optional string or null`

      Organization ID this activity is associated with

    - `organization_uuid: optional string or null`

      Organization UUID where the activity occurred. Null when the activity is not tied to an organization (for example, login and logout events or calls to the Compliance API).

    - `project_type: optional string or null`

      The project's type after the update: "project", "template", or "design_system". Present only when the update changed it.

    - `updated_fields: optional array of string`

      Names of the fields changed by this update, e.g. "name", "description", "project_type", "design_systems".

  - `DesignProjectVersionRestored object`

    A Claude Design project's working tree was rolled back to a previously saved version, replacing its current files with that version's files.

    - `type: optional "design_project_version_restored"`

      default: design_project_version_restored

    - `actor: APIActor or UserActor or UnauthenticatedUserActor or 9 more`

      - `APIActor object`

        - `type: optional "api_actor"`

          default: api_actor

        - `api_key_id: string`

        - `ip_address: string`

        - `user_agent: string`

      - `UserActor object`

        - `type: optional "user_actor"`

          default: user_actor

        - `email_address: string`

          format: email

        - `ip_address: string`

        - `user_agent: string`

        - `user_id: string`

      - `UnauthenticatedUserActor object`

        - `type: optional "unauthenticated_user_actor"`

          default: unauthenticated_user_actor

        - `ip_address: string`

        - `user_agent: string`

        - `unauthenticated_email_address: optional string or null`

          format: email

      - `AnthropicActor object`

        - `type: optional "anthropic_actor"`

          default: anthropic_actor

        - `email_address: optional string or null`

          format: email

      - `SystemActor object`

        Automated background processing performed by Anthropic systems, acting
        without a user or customer credential.

        - `type: optional "system_actor"`

          default: system_actor

        - `service: optional string or null`

          Name of the automated process that performed the action, when known.

      - `AgentActor object`

        An agent acting under its own identity rather than a user's.

        - `type: optional "agent_actor"`

          default: agent_actor

        - `agent_id: string`

          The agent's ID, such as "cagt_01HX...".

      - `AdminAPIKeyActor object`

        - `type: optional "admin_api_key_actor"`

          default: admin_api_key_actor

        - `admin_api_key_id: string`

        - `ip_address: string`

        - `user_agent: string`

      - `ServiceAccountActor object`

        - `type: optional "service_account_actor"`

          default: service_account_actor

        - `ip_address: string`

        - `service_account_id: string`

        - `user_agent: string`

      - `ScimDirectorySyncActor object`

        - `type: optional "scim_directory_sync_actor"`

          default: scim_directory_sync_actor

        - `directory_id: string`

        - `workos_event_id: string`

        - `idp_connection_type: optional string or null`

      - `FederatedIdentityActor object`

        A federated external workload authenticated via a verified OIDC token.

        Carries the verified issuer, subject, and audience claims from the
        presented JWT.

        - `type: optional "federated_identity_actor"`

          default: federated_identity_actor

        - `issuer: string`

        - `subject: string`

        - `audience: optional array of string`

        - `ip_address: optional string or null`

        - `user_agent: optional string or null`

      - `FederatedActor object`

        An external identity asserted by a trusted provider — a cloud-provider
        gateway or a customer-registered federation issuer — acting without an
        Anthropic-provisioned account or service account.

        - `type: optional "federated_actor"`

          default: federated_actor

        - `provider: Aws or Azure or Gcp or Oidc`

          - `Aws object`

            Asserting party: the AWS account the organization is bound to.

            - `type: optional "aws"`

              default: aws

            - `account_id: string`

            - `signed_principal: string`

              The AWS-signed ARN of the IAM principal that requested the token.

          - `Azure object`

            Asserting party: the Azure subscription the organization is bound to.

            - `type: optional "azure"`

              default: azure

            - `subscription_id: string`

          - `Gcp object`

            Asserting party: the GCP project the organization is bound to.

            - `type: optional "gcp"`

              default: gcp

            - `project_number: string`

          - `Oidc object`

            Asserting party: a customer-registered OIDC federation issuer.

            - `type: optional "oidc"`

              default: oidc

            - `issuer: optional string or null`

              The federation issuer's URL. Null when the presented credential failed verification.

        - `ip_address: optional string or null`

        - `subject: optional string or null`

          The provider's verified identifier for the caller; its form depends on the provider.

        - `user_agent: optional string or null`

      - `AttestedDeviceActor object`

        An attested mobile device authenticated via Apple App Attest.

        - `type: optional "attested_device_actor"`

          default: attested_device_actor

        - `external_client_id: string`

        - `kid_hash: string`

        - `ip_address: optional string or null`

        - `user_agent: optional string or null`

    - `design_project_id: string`

      The Design project that was restored, e.g. "design_proj_01HX...".

    - `id: optional string`

      Unique identifier for the activity e.g. 'activity_abcd1234'

    - `created_at: optional string`

      When this activity occurred.

      format: date-time

    - `organization_id: optional string or null`

      Organization ID this activity is associated with

    - `organization_uuid: optional string or null`

      Organization UUID where the activity occurred. Null when the activity is not tied to an organization (for example, login and logout events or calls to the Compliance API).

    - `project_type: optional string or null`

      The project's type: "project", "template", or "design_system".

  - `DesignProjectViewed object`

    A Claude Design project's content was read. The surface field records which kind of read — a project open, a full-content read, a single-file read, a saved-version read, or an export request. The actor is the reader.

    This activity type is retired: project content reads are no longer
    recorded. Events of this type may still appear in feeds for reads that
    occurred while it was active.

    - `type: optional "design_project_viewed"`

      default: design_project_viewed

    - `actor: APIActor or UserActor or UnauthenticatedUserActor or 9 more`

      - `APIActor object`

        - `type: optional "api_actor"`

          default: api_actor

        - `api_key_id: string`

        - `ip_address: string`

        - `user_agent: string`

      - `UserActor object`

        - `type: optional "user_actor"`

          default: user_actor

        - `email_address: string`

          format: email

        - `ip_address: string`

        - `user_agent: string`

        - `user_id: string`

      - `UnauthenticatedUserActor object`

        - `type: optional "unauthenticated_user_actor"`

          default: unauthenticated_user_actor

        - `ip_address: string`

        - `user_agent: string`

        - `unauthenticated_email_address: optional string or null`

          format: email

      - `AnthropicActor object`

        - `type: optional "anthropic_actor"`

          default: anthropic_actor

        - `email_address: optional string or null`

          format: email

      - `SystemActor object`

        Automated background processing performed by Anthropic systems, acting
        without a user or customer credential.

        - `type: optional "system_actor"`

          default: system_actor

        - `service: optional string or null`

          Name of the automated process that performed the action, when known.

      - `AgentActor object`

        An agent acting under its own identity rather than a user's.

        - `type: optional "agent_actor"`

          default: agent_actor

        - `agent_id: string`

          The agent's ID, such as "cagt_01HX...".

      - `AdminAPIKeyActor object`

        - `type: optional "admin_api_key_actor"`

          default: admin_api_key_actor

        - `admin_api_key_id: string`

        - `ip_address: string`

        - `user_agent: string`

      - `ServiceAccountActor object`

        - `type: optional "service_account_actor"`

          default: service_account_actor

        - `ip_address: string`

        - `service_account_id: string`

        - `user_agent: string`

      - `ScimDirectorySyncActor object`

        - `type: optional "scim_directory_sync_actor"`

          default: scim_directory_sync_actor

        - `directory_id: string`

        - `workos_event_id: string`

        - `idp_connection_type: optional string or null`

      - `FederatedIdentityActor object`

        A federated external workload authenticated via a verified OIDC token.

        Carries the verified issuer, subject, and audience claims from the
        presented JWT.

        - `type: optional "federated_identity_actor"`

          default: federated_identity_actor

        - `issuer: string`

        - `subject: string`

        - `audience: optional array of string`

        - `ip_address: optional string or null`

        - `user_agent: optional string or null`

      - `FederatedActor object`

        An external identity asserted by a trusted provider — a cloud-provider
        gateway or a customer-registered federation issuer — acting without an
        Anthropic-provisioned account or service account.

        - `type: optional "federated_actor"`

          default: federated_actor

        - `provider: Aws or Azure or Gcp or Oidc`

          - `Aws object`

            Asserting party: the AWS account the organization is bound to.

            - `type: optional "aws"`

              default: aws

            - `account_id: string`

            - `signed_principal: string`

              The AWS-signed ARN of the IAM principal that requested the token.

          - `Azure object`

            Asserting party: the Azure subscription the organization is bound to.

            - `type: optional "azure"`

              default: azure

            - `subscription_id: string`

          - `Gcp object`

            Asserting party: the GCP project the organization is bound to.

            - `type: optional "gcp"`

              default: gcp

            - `project_number: string`

          - `Oidc object`

            Asserting party: a customer-registered OIDC federation issuer.

            - `type: optional "oidc"`

              default: oidc

            - `issuer: optional string or null`

              The federation issuer's URL. Null when the presented credential failed verification.

        - `ip_address: optional string or null`

        - `subject: optional string or null`

          The provider's verified identifier for the caller; its form depends on the provider.

        - `user_agent: optional string or null`

      - `AttestedDeviceActor object`

        An attested mobile device authenticated via Apple App Attest.

        - `type: optional "attested_device_actor"`

          default: attested_device_actor

        - `external_client_id: string`

        - `kid_hash: string`

        - `ip_address: optional string or null`

        - `user_agent: optional string or null`

    - `design_project_id: string`

      The Design project whose content was read, e.g. "design_proj_01HX...".

    - `surface: string`

      Which read surface recorded this open: "project" (the project was opened), "project_data" (the project's full contents were read or made readable — either a direct data read, which also includes the project's conversations when the reader's access extends to them, or a render-token request, which exposes the project's files for the token's lifetime; the two share this value and are not distinguished), "file" (one of the project's files was read), "version" (a saved version of the project's files, including their contents, was read — version-history browsing that lists names without contents is not recorded), or "export" (an authenticated export of the project's contents was requested).

    - `id: optional string`

      Unique identifier for the activity e.g. 'activity_abcd1234'

    - `access_via: optional string or null`

      How the viewer was authorized to open the project: "owner" (the project's owner), "member_grant" (an individually invited member), "org_link" (org-wide link sharing), "trusted_service" (an authorized agent), or "design_system_reference" (an indirect read of a design system through a project that uses it).

    - `created_at: optional string`

      When this activity occurred.

      format: date-time

    - `organization_id: optional string or null`

      Organization ID this activity is associated with

    - `organization_uuid: optional string or null`

      Organization UUID where the activity occurred. Null when the activity is not tied to an organization (for example, login and logout events or calls to the Compliance API).

    - `project_type: optional string or null`

      The project's type: "project", "template", or "design_system".

  - `DesignSystemsMigrationStarted object`

    A member started a migration run that publishes Claude Design projects, of the types listed in project_types, as claude.ai artifacts.

    - `type: optional "design_systems_migration_started"`

      default: design_systems_migration_started

    - `actor: APIActor or UserActor or UnauthenticatedUserActor or 9 more`

      - `APIActor object`

        - `type: optional "api_actor"`

          default: api_actor

        - `api_key_id: string`

        - `ip_address: string`

        - `user_agent: string`

      - `UserActor object`

        - `type: optional "user_actor"`

          default: user_actor

        - `email_address: string`

          format: email

        - `ip_address: string`

        - `user_agent: string`

        - `user_id: string`

      - `UnauthenticatedUserActor object`

        - `type: optional "unauthenticated_user_actor"`

          default: unauthenticated_user_actor

        - `ip_address: string`

        - `user_agent: string`

        - `unauthenticated_email_address: optional string or null`

          format: email

      - `AnthropicActor object`

        - `type: optional "anthropic_actor"`

          default: anthropic_actor

        - `email_address: optional string or null`

          format: email

      - `SystemActor object`

        Automated background processing performed by Anthropic systems, acting
        without a user or customer credential.

        - `type: optional "system_actor"`

          default: system_actor

        - `service: optional string or null`

          Name of the automated process that performed the action, when known.

      - `AgentActor object`

        An agent acting under its own identity rather than a user's.

        - `type: optional "agent_actor"`

          default: agent_actor

        - `agent_id: string`

          The agent's ID, such as "cagt_01HX...".

      - `AdminAPIKeyActor object`

        - `type: optional "admin_api_key_actor"`

          default: admin_api_key_actor

        - `admin_api_key_id: string`

        - `ip_address: string`

        - `user_agent: string`

      - `ServiceAccountActor object`

        - `type: optional "service_account_actor"`

          default: service_account_actor

        - `ip_address: string`

        - `service_account_id: string`

        - `user_agent: string`

      - `ScimDirectorySyncActor object`

        - `type: optional "scim_directory_sync_actor"`

          default: scim_directory_sync_actor

        - `directory_id: string`

        - `workos_event_id: string`

        - `idp_connection_type: optional string or null`

      - `FederatedIdentityActor object`

        A federated external workload authenticated via a verified OIDC token.

        Carries the verified issuer, subject, and audience claims from the
        presented JWT.

        - `type: optional "federated_identity_actor"`

          default: federated_identity_actor

        - `issuer: string`

        - `subject: string`

        - `audience: optional array of string`

        - `ip_address: optional string or null`

        - `user_agent: optional string or null`

      - `FederatedActor object`

        An external identity asserted by a trusted provider — a cloud-provider
        gateway or a customer-registered federation issuer — acting without an
        Anthropic-provisioned account or service account.

        - `type: optional "federated_actor"`

          default: federated_actor

        - `provider: Aws or Azure or Gcp or Oidc`

          - `Aws object`

            Asserting party: the AWS account the organization is bound to.

            - `type: optional "aws"`

              default: aws

            - `account_id: string`

            - `signed_principal: string`

              The AWS-signed ARN of the IAM principal that requested the token.

          - `Azure object`

            Asserting party: the Azure subscription the organization is bound to.

            - `type: optional "azure"`

              default: azure

            - `subscription_id: string`

          - `Gcp object`

            Asserting party: the GCP project the organization is bound to.

            - `type: optional "gcp"`

              default: gcp

            - `project_number: string`

          - `Oidc object`

            Asserting party: a customer-registered OIDC federation issuer.

            - `type: optional "oidc"`

              default: oidc

            - `issuer: optional string or null`

              The federation issuer's URL. Null when the presented credential failed verification.

        - `ip_address: optional string or null`

        - `subject: optional string or null`

          The provider's verified identifier for the caller; its form depends on the provider.

        - `user_agent: optional string or null`

      - `AttestedDeviceActor object`

        An attested mobile device authenticated via Apple App Attest.

        - `type: optional "attested_device_actor"`

          default: attested_device_actor

        - `external_client_id: string`

        - `kid_hash: string`

        - `ip_address: optional string or null`

        - `user_agent: optional string or null`

    - `design_systems_migration_id: string`

      The migration that was started, e.g. "dsmg_01HX...". Each design_project_artifact_published activity the migration causes carries the same value.

    - `id: optional string`

      Unique identifier for the activity e.g. 'activity_abcd1234'

    - `created_at: optional string`

      When this activity occurred.

      format: date-time

    - `omits_unsupported_files: optional boolean or null`

      True when the member who started a migration of the whole organization chose to publish projects without the files a claude.ai artifact cannot hold, where those files were all that kept a project from being published whole. Otherwise absent, including on activities recorded before this field existed. A migration can leave files out in other ways that this field does not record.

    - `organization_id: optional string or null`

      Organization ID this activity is associated with

    - `organization_uuid: optional string or null`

      Organization UUID where the activity occurred. Null when the activity is not tied to an organization (for example, login and logout events or calls to the Compliance API).

    - `project_types: optional array of string`

      The types of Claude Design project the migration covers: any of "design_system", "template" and "project". Empty on activities recorded before this field existed.

  - `DesignSystemsMigrationStopRequested object`

    A member asked to stop a migration of Claude Design projects to claude.ai artifacts before it ended: from then on the migration starts publishing no further projects and does not interrupt any it is already publishing. Only an accepted request is recorded, and at most one for each migration.

    - `type: optional "design_systems_migration_stop_requested"`

      default: design_systems_migration_stop_requested

    - `actor: APIActor or UserActor or UnauthenticatedUserActor or 9 more`

      - `APIActor object`

        - `type: optional "api_actor"`

          default: api_actor

        - `api_key_id: string`

        - `ip_address: string`

        - `user_agent: string`

      - `UserActor object`

        - `type: optional "user_actor"`

          default: user_actor

        - `email_address: string`

          format: email

        - `ip_address: string`

        - `user_agent: string`

        - `user_id: string`

      - `UnauthenticatedUserActor object`

        - `type: optional "unauthenticated_user_actor"`

          default: unauthenticated_user_actor

        - `ip_address: string`

        - `user_agent: string`

        - `unauthenticated_email_address: optional string or null`

          format: email

      - `AnthropicActor object`

        - `type: optional "anthropic_actor"`

          default: anthropic_actor

        - `email_address: optional string or null`

          format: email

      - `SystemActor object`

        Automated background processing performed by Anthropic systems, acting
        without a user or customer credential.

        - `type: optional "system_actor"`

          default: system_actor

        - `service: optional string or null`

          Name of the automated process that performed the action, when known.

      - `AgentActor object`

        An agent acting under its own identity rather than a user's.

        - `type: optional "agent_actor"`

          default: agent_actor

        - `agent_id: string`

          The agent's ID, such as "cagt_01HX...".

      - `AdminAPIKeyActor object`

        - `type: optional "admin_api_key_actor"`

          default: admin_api_key_actor

        - `admin_api_key_id: string`

        - `ip_address: string`

        - `user_agent: string`

      - `ServiceAccountActor object`

        - `type: optional "service_account_actor"`

          default: service_account_actor

        - `ip_address: string`

        - `service_account_id: string`

        - `user_agent: string`

      - `ScimDirectorySyncActor object`

        - `type: optional "scim_directory_sync_actor"`

          default: scim_directory_sync_actor

        - `directory_id: string`

        - `workos_event_id: string`

        - `idp_connection_type: optional string or null`

      - `FederatedIdentityActor object`

        A federated external workload authenticated via a verified OIDC token.

        Carries the verified issuer, subject, and audience claims from the
        presented JWT.

        - `type: optional "federated_identity_actor"`

          default: federated_identity_actor

        - `issuer: string`

        - `subject: string`

        - `audience: optional array of string`

        - `ip_address: optional string or null`

        - `user_agent: optional string or null`

      - `FederatedActor object`

        An external identity asserted by a trusted provider — a cloud-provider
        gateway or a customer-registered federation issuer — acting without an
        Anthropic-provisioned account or service account.

        - `type: optional "federated_actor"`

          default: federated_actor

        - `provider: Aws or Azure or Gcp or Oidc`

          - `Aws object`

            Asserting party: the AWS account the organization is bound to.

            - `type: optional "aws"`

              default: aws

            - `account_id: string`

            - `signed_principal: string`

              The AWS-signed ARN of the IAM principal that requested the token.

          - `Azure object`

            Asserting party: the Azure subscription the organization is bound to.

            - `type: optional "azure"`

              default: azure

            - `subscription_id: string`

          - `Gcp object`

            Asserting party: the GCP project the organization is bound to.

            - `type: optional "gcp"`

              default: gcp

            - `project_number: string`

          - `Oidc object`

            Asserting party: a customer-registered OIDC federation issuer.

            - `type: optional "oidc"`

              default: oidc

            - `issuer: optional string or null`

              The federation issuer's URL. Null when the presented credential failed verification.

        - `ip_address: optional string or null`

        - `subject: optional string or null`

          The provider's verified identifier for the caller; its form depends on the provider.

        - `user_agent: optional string or null`

      - `AttestedDeviceActor object`

        An attested mobile device authenticated via Apple App Attest.

        - `type: optional "attested_device_actor"`

          default: attested_device_actor

        - `external_client_id: string`

        - `kid_hash: string`

        - `ip_address: optional string or null`

        - `user_agent: optional string or null`

    - `design_systems_migration_id: string`

      The migration that the member asked to stop, as named by its design_systems_migration_started activity, e.g. "dsmg_01HX...".

    - `id: optional string`

      Unique identifier for the activity e.g. 'activity_abcd1234'

    - `created_at: optional string`

      When this activity occurred.

      format: date-time

    - `organization_id: optional string or null`

      Organization ID this activity is associated with

    - `organization_uuid: optional string or null`

      Organization UUID where the activity occurred. Null when the activity is not tied to an organization (for example, login and logout events or calls to the Compliance API).

  - `DesktopExtensionAllowlisted object`

    A desktop extension was added to an org's allowlist.

    - `type: optional "desktop_extension_allowlisted"`

      default: desktop_extension_allowlisted

    - `actor: APIActor or UserActor or UnauthenticatedUserActor or 9 more`

      - `APIActor object`

        - `type: optional "api_actor"`

          default: api_actor

        - `api_key_id: string`

        - `ip_address: string`

        - `user_agent: string`

      - `UserActor object`

        - `type: optional "user_actor"`

          default: user_actor

        - `email_address: string`

          format: email

        - `ip_address: string`

        - `user_agent: string`

        - `user_id: string`

      - `UnauthenticatedUserActor object`

        - `type: optional "unauthenticated_user_actor"`

          default: unauthenticated_user_actor

        - `ip_address: string`

        - `user_agent: string`

        - `unauthenticated_email_address: optional string or null`

          format: email

      - `AnthropicActor object`

        - `type: optional "anthropic_actor"`

          default: anthropic_actor

        - `email_address: optional string or null`

          format: email

      - `SystemActor object`

        Automated background processing performed by Anthropic systems, acting
        without a user or customer credential.

        - `type: optional "system_actor"`

          default: system_actor

        - `service: optional string or null`

          Name of the automated process that performed the action, when known.

      - `AgentActor object`

        An agent acting under its own identity rather than a user's.

        - `type: optional "agent_actor"`

          default: agent_actor

        - `agent_id: string`

          The agent's ID, such as "cagt_01HX...".

      - `AdminAPIKeyActor object`

        - `type: optional "admin_api_key_actor"`

          default: admin_api_key_actor

        - `admin_api_key_id: string`

        - `ip_address: string`

        - `user_agent: string`

      - `ServiceAccountActor object`

        - `type: optional "service_account_actor"`

          default: service_account_actor

        - `ip_address: string`

        - `service_account_id: string`

        - `user_agent: string`

      - `ScimDirectorySyncActor object`

        - `type: optional "scim_directory_sync_actor"`

          default: scim_directory_sync_actor

        - `directory_id: string`

        - `workos_event_id: string`

        - `idp_connection_type: optional string or null`

      - `FederatedIdentityActor object`

        A federated external workload authenticated via a verified OIDC token.

        Carries the verified issuer, subject, and audience claims from the
        presented JWT.

        - `type: optional "federated_identity_actor"`

          default: federated_identity_actor

        - `issuer: string`

        - `subject: string`

        - `audience: optional array of string`

        - `ip_address: optional string or null`

        - `user_agent: optional string or null`

      - `FederatedActor object`

        An external identity asserted by a trusted provider — a cloud-provider
        gateway or a customer-registered federation issuer — acting without an
        Anthropic-provisioned account or service account.

        - `type: optional "federated_actor"`

          default: federated_actor

        - `provider: Aws or Azure or Gcp or Oidc`

          - `Aws object`

            Asserting party: the AWS account the organization is bound to.

            - `type: optional "aws"`

              default: aws

            - `account_id: string`

            - `signed_principal: string`

              The AWS-signed ARN of the IAM principal that requested the token.

          - `Azure object`

            Asserting party: the Azure subscription the organization is bound to.

            - `type: optional "azure"`

              default: azure

            - `subscription_id: string`

          - `Gcp object`

            Asserting party: the GCP project the organization is bound to.

            - `type: optional "gcp"`

              default: gcp

            - `project_number: string`

          - `Oidc object`

            Asserting party: a customer-registered OIDC federation issuer.

            - `type: optional "oidc"`

              default: oidc

            - `issuer: optional string or null`

              The federation issuer's URL. Null when the presented credential failed verification.

        - `ip_address: optional string or null`

        - `subject: optional string or null`

          The provider's verified identifier for the caller; its form depends on the provider.

        - `user_agent: optional string or null`

      - `AttestedDeviceActor object`

        An attested mobile device authenticated via Apple App Attest.

        - `type: optional "attested_device_actor"`

          default: attested_device_actor

        - `external_client_id: string`

        - `kid_hash: string`

        - `ip_address: optional string or null`

        - `user_agent: optional string or null`

    - `extension_id: string`

      Allowlisted DXT extension ID

    - `id: optional string`

      Unique identifier for the activity e.g. 'activity_abcd1234'

    - `attestations: optional array of object`

      Legal attestations given with this change, such as "safe_for_phi"; empty when the request carried none.

      - `type: string`

        Attestation type, such as "safe_for_phi" (acceptance of the HIPAA notice shown for the change).

      - `content_hash: string`

        Digest of the legal text that was accepted, identifying its version, as the actor's client reported it (not verified against a known document).

    - `created_at: optional string`

      When this activity occurred.

      format: date-time

    - `organization_id: optional string or null`

      Organization ID this activity is associated with

    - `organization_uuid: optional string or null`

      Organization UUID where the activity occurred. Null when the activity is not tied to an organization (for example, login and logout events or calls to the Compliance API).

  - `DesktopExtensionBlocklisted object`

    A desktop extension was added to the global blocklist.

    - `type: optional "desktop_extension_blocklisted"`

      default: desktop_extension_blocklisted

    - `actor: APIActor or UserActor or UnauthenticatedUserActor or 9 more`

      - `APIActor object`

        - `type: optional "api_actor"`

          default: api_actor

        - `api_key_id: string`

        - `ip_address: string`

        - `user_agent: string`

      - `UserActor object`

        - `type: optional "user_actor"`

          default: user_actor

        - `email_address: string`

          format: email

        - `ip_address: string`

        - `user_agent: string`

        - `user_id: string`

      - `UnauthenticatedUserActor object`

        - `type: optional "unauthenticated_user_actor"`

          default: unauthenticated_user_actor

        - `ip_address: string`

        - `user_agent: string`

        - `unauthenticated_email_address: optional string or null`

          format: email

      - `AnthropicActor object`

        - `type: optional "anthropic_actor"`

          default: anthropic_actor

        - `email_address: optional string or null`

          format: email

      - `SystemActor object`

        Automated background processing performed by Anthropic systems, acting
        without a user or customer credential.

        - `type: optional "system_actor"`

          default: system_actor

        - `service: optional string or null`

          Name of the automated process that performed the action, when known.

      - `AgentActor object`

        An agent acting under its own identity rather than a user's.

        - `type: optional "agent_actor"`

          default: agent_actor

        - `agent_id: string`

          The agent's ID, such as "cagt_01HX...".

      - `AdminAPIKeyActor object`

        - `type: optional "admin_api_key_actor"`

          default: admin_api_key_actor

        - `admin_api_key_id: string`

        - `ip_address: string`

        - `user_agent: string`

      - `ServiceAccountActor object`

        - `type: optional "service_account_actor"`

          default: service_account_actor

        - `ip_address: string`

        - `service_account_id: string`

        - `user_agent: string`

      - `ScimDirectorySyncActor object`

        - `type: optional "scim_directory_sync_actor"`

          default: scim_directory_sync_actor

        - `directory_id: string`

        - `workos_event_id: string`

        - `idp_connection_type: optional string or null`

      - `FederatedIdentityActor object`

        A federated external workload authenticated via a verified OIDC token.

        Carries the verified issuer, subject, and audience claims from the
        presented JWT.

        - `type: optional "federated_identity_actor"`

          default: federated_identity_actor

        - `issuer: string`

        - `subject: string`

        - `audience: optional array of string`

        - `ip_address: optional string or null`

        - `user_agent: optional string or null`

      - `FederatedActor object`

        An external identity asserted by a trusted provider — a cloud-provider
        gateway or a customer-registered federation issuer — acting without an
        Anthropic-provisioned account or service account.

        - `type: optional "federated_actor"`

          default: federated_actor

        - `provider: Aws or Azure or Gcp or Oidc`

          - `Aws object`

            Asserting party: the AWS account the organization is bound to.

            - `type: optional "aws"`

              default: aws

            - `account_id: string`

            - `signed_principal: string`

              The AWS-signed ARN of the IAM principal that requested the token.

          - `Azure object`

            Asserting party: the Azure subscription the organization is bound to.

            - `type: optional "azure"`

              default: azure

            - `subscription_id: string`

          - `Gcp object`

            Asserting party: the GCP project the organization is bound to.

            - `type: optional "gcp"`

              default: gcp

            - `project_number: string`

          - `Oidc object`

            Asserting party: a customer-registered OIDC federation issuer.

            - `type: optional "oidc"`

              default: oidc

            - `issuer: optional string or null`

              The federation issuer's URL. Null when the presented credential failed verification.

        - `ip_address: optional string or null`

        - `subject: optional string or null`

          The provider's verified identifier for the caller; its form depends on the provider.

        - `user_agent: optional string or null`

      - `AttestedDeviceActor object`

        An attested mobile device authenticated via Apple App Attest.

        - `type: optional "attested_device_actor"`

          default: attested_device_actor

        - `external_client_id: string`

        - `kid_hash: string`

        - `ip_address: optional string or null`

        - `user_agent: optional string or null`

    - `extension_id: string`

      Blocklisted DXT extension ID

    - `id: optional string`

      Unique identifier for the activity e.g. 'activity_abcd1234'

    - `created_at: optional string`

      When this activity occurred.

      format: date-time

    - `organization_id: optional string or null`

      Organization ID this activity is associated with

    - `organization_uuid: optional string or null`

      Organization UUID where the activity occurred. Null when the activity is not tied to an organization (for example, login and logout events or calls to the Compliance API).

  - `DesktopExtensionDeleted object`

    A desktop extension was deleted, either globally by an admin or org-scoped by an org owner.

    - `type: optional "desktop_extension_deleted"`

      default: desktop_extension_deleted

    - `actor: APIActor or UserActor or UnauthenticatedUserActor or 9 more`

      - `APIActor object`

        - `type: optional "api_actor"`

          default: api_actor

        - `api_key_id: string`

        - `ip_address: string`

        - `user_agent: string`

      - `UserActor object`

        - `type: optional "user_actor"`

          default: user_actor

        - `email_address: string`

          format: email

        - `ip_address: string`

        - `user_agent: string`

        - `user_id: string`

      - `UnauthenticatedUserActor object`

        - `type: optional "unauthenticated_user_actor"`

          default: unauthenticated_user_actor

        - `ip_address: string`

        - `user_agent: string`

        - `unauthenticated_email_address: optional string or null`

          format: email

      - `AnthropicActor object`

        - `type: optional "anthropic_actor"`

          default: anthropic_actor

        - `email_address: optional string or null`

          format: email

      - `SystemActor object`

        Automated background processing performed by Anthropic systems, acting
        without a user or customer credential.

        - `type: optional "system_actor"`

          default: system_actor

        - `service: optional string or null`

          Name of the automated process that performed the action, when known.

      - `AgentActor object`

        An agent acting under its own identity rather than a user's.

        - `type: optional "agent_actor"`

          default: agent_actor

        - `agent_id: string`

          The agent's ID, such as "cagt_01HX...".

      - `AdminAPIKeyActor object`

        - `type: optional "admin_api_key_actor"`

          default: admin_api_key_actor

        - `admin_api_key_id: string`

        - `ip_address: string`

        - `user_agent: string`

      - `ServiceAccountActor object`

        - `type: optional "service_account_actor"`

          default: service_account_actor

        - `ip_address: string`

        - `service_account_id: string`

        - `user_agent: string`

      - `ScimDirectorySyncActor object`

        - `type: optional "scim_directory_sync_actor"`

          default: scim_directory_sync_actor

        - `directory_id: string`

        - `workos_event_id: string`

        - `idp_connection_type: optional string or null`

      - `FederatedIdentityActor object`

        A federated external workload authenticated via a verified OIDC token.

        Carries the verified issuer, subject, and audience claims from the
        presented JWT.

        - `type: optional "federated_identity_actor"`

          default: federated_identity_actor

        - `issuer: string`

        - `subject: string`

        - `audience: optional array of string`

        - `ip_address: optional string or null`

        - `user_agent: optional string or null`

      - `FederatedActor object`

        An external identity asserted by a trusted provider — a cloud-provider
        gateway or a customer-registered federation issuer — acting without an
        Anthropic-provisioned account or service account.

        - `type: optional "federated_actor"`

          default: federated_actor

        - `provider: Aws or Azure or Gcp or Oidc`

          - `Aws object`

            Asserting party: the AWS account the organization is bound to.

            - `type: optional "aws"`

              default: aws

            - `account_id: string`

            - `signed_principal: string`

              The AWS-signed ARN of the IAM principal that requested the token.

          - `Azure object`

            Asserting party: the Azure subscription the organization is bound to.

            - `type: optional "azure"`

              default: azure

            - `subscription_id: string`

          - `Gcp object`

            Asserting party: the GCP project the organization is bound to.

            - `type: optional "gcp"`

              default: gcp

            - `project_number: string`

          - `Oidc object`

            Asserting party: a customer-registered OIDC federation issuer.

            - `type: optional "oidc"`

              default: oidc

            - `issuer: optional string or null`

              The federation issuer's URL. Null when the presented credential failed verification.

        - `ip_address: optional string or null`

        - `subject: optional string or null`

          The provider's verified identifier for the caller; its form depends on the provider.

        - `user_agent: optional string or null`

      - `AttestedDeviceActor object`

        An attested mobile device authenticated via Apple App Attest.

        - `type: optional "attested_device_actor"`

          default: attested_device_actor

        - `external_client_id: string`

        - `kid_hash: string`

        - `ip_address: optional string or null`

        - `user_agent: optional string or null`

    - `extension_id: string`

      DXT extension ID

    - `id: optional string`

      Unique identifier for the activity e.g. 'activity_abcd1234'

    - `created_at: optional string`

      When this activity occurred.

      format: date-time

    - `organization_id: optional string or null`

      Organization ID this activity is associated with

    - `organization_uuid: optional string or null`

      Organization UUID where the activity occurred. Null when the activity is not tied to an organization (for example, login and logout events or calls to the Compliance API).

    - `version: optional string or null`

      Specific version deleted (null if all versions)

  - `DesktopExtensionRemovedFromAllowlist object`

    A desktop extension was removed from an org's allowlist.

    - `type: optional "desktop_extension_removed_from_allowlist"`

      default: desktop_extension_removed_from_allowlist

    - `actor: APIActor or UserActor or UnauthenticatedUserActor or 9 more`

      - `APIActor object`

        - `type: optional "api_actor"`

          default: api_actor

        - `api_key_id: string`

        - `ip_address: string`

        - `user_agent: string`

      - `UserActor object`

        - `type: optional "user_actor"`

          default: user_actor

        - `email_address: string`

          format: email

        - `ip_address: string`

        - `user_agent: string`

        - `user_id: string`

      - `UnauthenticatedUserActor object`

        - `type: optional "unauthenticated_user_actor"`

          default: unauthenticated_user_actor

        - `ip_address: string`

        - `user_agent: string`

        - `unauthenticated_email_address: optional string or null`

          format: email

      - `AnthropicActor object`

        - `type: optional "anthropic_actor"`

          default: anthropic_actor

        - `email_address: optional string or null`

          format: email

      - `SystemActor object`

        Automated background processing performed by Anthropic systems, acting
        without a user or customer credential.

        - `type: optional "system_actor"`

          default: system_actor

        - `service: optional string or null`

          Name of the automated process that performed the action, when known.

      - `AgentActor object`

        An agent acting under its own identity rather than a user's.

        - `type: optional "agent_actor"`

          default: agent_actor

        - `agent_id: string`

          The agent's ID, such as "cagt_01HX...".

      - `AdminAPIKeyActor object`

        - `type: optional "admin_api_key_actor"`

          default: admin_api_key_actor

        - `admin_api_key_id: string`

        - `ip_address: string`

        - `user_agent: string`

      - `ServiceAccountActor object`

        - `type: optional "service_account_actor"`

          default: service_account_actor

        - `ip_address: string`

        - `service_account_id: string`

        - `user_agent: string`

      - `ScimDirectorySyncActor object`

        - `type: optional "scim_directory_sync_actor"`

          default: scim_directory_sync_actor

        - `directory_id: string`

        - `workos_event_id: string`

        - `idp_connection_type: optional string or null`

      - `FederatedIdentityActor object`

        A federated external workload authenticated via a verified OIDC token.

        Carries the verified issuer, subject, and audience claims from the
        presented JWT.

        - `type: optional "federated_identity_actor"`

          default: federated_identity_actor

        - `issuer: string`

        - `subject: string`

        - `audience: optional array of string`

        - `ip_address: optional string or null`

        - `user_agent: optional string or null`

      - `FederatedActor object`

        An external identity asserted by a trusted provider — a cloud-provider
        gateway or a customer-registered federation issuer — acting without an
        Anthropic-provisioned account or service account.

        - `type: optional "federated_actor"`

          default: federated_actor

        - `provider: Aws or Azure or Gcp or Oidc`

          - `Aws object`

            Asserting party: the AWS account the organization is bound to.

            - `type: optional "aws"`

              default: aws

            - `account_id: string`

            - `signed_principal: string`

              The AWS-signed ARN of the IAM principal that requested the token.

          - `Azure object`

            Asserting party: the Azure subscription the organization is bound to.

            - `type: optional "azure"`

              default: azure

            - `subscription_id: string`

          - `Gcp object`

            Asserting party: the GCP project the organization is bound to.

            - `type: optional "gcp"`

              default: gcp

            - `project_number: string`

          - `Oidc object`

            Asserting party: a customer-registered OIDC federation issuer.

            - `type: optional "oidc"`

              default: oidc

            - `issuer: optional string or null`

              The federation issuer's URL. Null when the presented credential failed verification.

        - `ip_address: optional string or null`

        - `subject: optional string or null`

          The provider's verified identifier for the caller; its form depends on the provider.

        - `user_agent: optional string or null`

      - `AttestedDeviceActor object`

        An attested mobile device authenticated via Apple App Attest.

        - `type: optional "attested_device_actor"`

          default: attested_device_actor

        - `external_client_id: string`

        - `kid_hash: string`

        - `ip_address: optional string or null`

        - `user_agent: optional string or null`

    - `extension_id: string`

      DXT extension ID removed from allowlist

    - `id: optional string`

      Unique identifier for the activity e.g. 'activity_abcd1234'

    - `created_at: optional string`

      When this activity occurred.

      format: date-time

    - `organization_id: optional string or null`

      Organization ID this activity is associated with

    - `organization_uuid: optional string or null`

      Organization UUID where the activity occurred. Null when the activity is not tied to an organization (for example, login and logout events or calls to the Compliance API).

  - `DesktopExtensionUnblocked object`

    A desktop extension was removed from the global blocklist.

    - `type: optional "desktop_extension_unblocked"`

      default: desktop_extension_unblocked

    - `actor: APIActor or UserActor or UnauthenticatedUserActor or 9 more`

      - `APIActor object`

        - `type: optional "api_actor"`

          default: api_actor

        - `api_key_id: string`

        - `ip_address: string`

        - `user_agent: string`

      - `UserActor object`

        - `type: optional "user_actor"`

          default: user_actor

        - `email_address: string`

          format: email

        - `ip_address: string`

        - `user_agent: string`

        - `user_id: string`

      - `UnauthenticatedUserActor object`

        - `type: optional "unauthenticated_user_actor"`

          default: unauthenticated_user_actor

        - `ip_address: string`

        - `user_agent: string`

        - `unauthenticated_email_address: optional string or null`

          format: email

      - `AnthropicActor object`

        - `type: optional "anthropic_actor"`

          default: anthropic_actor

        - `email_address: optional string or null`

          format: email

      - `SystemActor object`

        Automated background processing performed by Anthropic systems, acting
        without a user or customer credential.

        - `type: optional "system_actor"`

          default: system_actor

        - `service: optional string or null`

          Name of the automated process that performed the action, when known.

      - `AgentActor object`

        An agent acting under its own identity rather than a user's.

        - `type: optional "agent_actor"`

          default: agent_actor

        - `agent_id: string`

          The agent's ID, such as "cagt_01HX...".

      - `AdminAPIKeyActor object`

        - `type: optional "admin_api_key_actor"`

          default: admin_api_key_actor

        - `admin_api_key_id: string`

        - `ip_address: string`

        - `user_agent: string`

      - `ServiceAccountActor object`

        - `type: optional "service_account_actor"`

          default: service_account_actor

        - `ip_address: string`

        - `service_account_id: string`

        - `user_agent: string`

      - `ScimDirectorySyncActor object`

        - `type: optional "scim_directory_sync_actor"`

          default: scim_directory_sync_actor

        - `directory_id: string`

        - `workos_event_id: string`

        - `idp_connection_type: optional string or null`

      - `FederatedIdentityActor object`

        A federated external workload authenticated via a verified OIDC token.

        Carries the verified issuer, subject, and audience claims from the
        presented JWT.

        - `type: optional "federated_identity_actor"`

          default: federated_identity_actor

        - `issuer: string`

        - `subject: string`

        - `audience: optional array of string`

        - `ip_address: optional string or null`

        - `user_agent: optional string or null`

      - `FederatedActor object`

        An external identity asserted by a trusted provider — a cloud-provider
        gateway or a customer-registered federation issuer — acting without an
        Anthropic-provisioned account or service account.

        - `type: optional "federated_actor"`

          default: federated_actor

        - `provider: Aws or Azure or Gcp or Oidc`

          - `Aws object`

            Asserting party: the AWS account the organization is bound to.

            - `type: optional "aws"`

              default: aws

            - `account_id: string`

            - `signed_principal: string`

              The AWS-signed ARN of the IAM principal that requested the token.

          - `Azure object`

            Asserting party: the Azure subscription the organization is bound to.

            - `type: optional "azure"`

              default: azure

            - `subscription_id: string`

          - `Gcp object`

            Asserting party: the GCP project the organization is bound to.

            - `type: optional "gcp"`

              default: gcp

            - `project_number: string`

          - `Oidc object`

            Asserting party: a customer-registered OIDC federation issuer.

            - `type: optional "oidc"`

              default: oidc

            - `issuer: optional string or null`

              The federation issuer's URL. Null when the presented credential failed verification.

        - `ip_address: optional string or null`

        - `subject: optional string or null`

          The provider's verified identifier for the caller; its form depends on the provider.

        - `user_agent: optional string or null`

      - `AttestedDeviceActor object`

        An attested mobile device authenticated via Apple App Attest.

        - `type: optional "attested_device_actor"`

          default: attested_device_actor

        - `external_client_id: string`

        - `kid_hash: string`

        - `ip_address: optional string or null`

        - `user_agent: optional string or null`

    - `extension_id: string`

      Unblocked DXT extension ID

    - `id: optional string`

      Unique identifier for the activity e.g. 'activity_abcd1234'

    - `created_at: optional string`

      When this activity occurred.

      format: date-time

    - `organization_id: optional string or null`

      Organization ID this activity is associated with

    - `organization_uuid: optional string or null`

      Organization UUID where the activity occurred. Null when the activity is not tied to an organization (for example, login and logout events or calls to the Compliance API).

  - `DesktopExtensionUploaded object`

    A desktop extension was uploaded, either globally by an admin or org-scoped by an org owner.

    - `type: optional "desktop_extension_uploaded"`

      default: desktop_extension_uploaded

    - `actor: APIActor or UserActor or UnauthenticatedUserActor or 9 more`

      - `APIActor object`

        - `type: optional "api_actor"`

          default: api_actor

        - `api_key_id: string`

        - `ip_address: string`

        - `user_agent: string`

      - `UserActor object`

        - `type: optional "user_actor"`

          default: user_actor

        - `email_address: string`

          format: email

        - `ip_address: string`

        - `user_agent: string`

        - `user_id: string`

      - `UnauthenticatedUserActor object`

        - `type: optional "unauthenticated_user_actor"`

          default: unauthenticated_user_actor

        - `ip_address: string`

        - `user_agent: string`

        - `unauthenticated_email_address: optional string or null`

          format: email

      - `AnthropicActor object`

        - `type: optional "anthropic_actor"`

          default: anthropic_actor

        - `email_address: optional string or null`

          format: email

      - `SystemActor object`

        Automated background processing performed by Anthropic systems, acting
        without a user or customer credential.

        - `type: optional "system_actor"`

          default: system_actor

        - `service: optional string or null`

          Name of the automated process that performed the action, when known.

      - `AgentActor object`

        An agent acting under its own identity rather than a user's.

        - `type: optional "agent_actor"`

          default: agent_actor

        - `agent_id: string`

          The agent's ID, such as "cagt_01HX...".

      - `AdminAPIKeyActor object`

        - `type: optional "admin_api_key_actor"`

          default: admin_api_key_actor

        - `admin_api_key_id: string`

        - `ip_address: string`

        - `user_agent: string`

      - `ServiceAccountActor object`

        - `type: optional "service_account_actor"`

          default: service_account_actor

        - `ip_address: string`

        - `service_account_id: string`

        - `user_agent: string`

      - `ScimDirectorySyncActor object`

        - `type: optional "scim_directory_sync_actor"`

          default: scim_directory_sync_actor

        - `directory_id: string`

        - `workos_event_id: string`

        - `idp_connection_type: optional string or null`

      - `FederatedIdentityActor object`

        A federated external workload authenticated via a verified OIDC token.

        Carries the verified issuer, subject, and audience claims from the
        presented JWT.

        - `type: optional "federated_identity_actor"`

          default: federated_identity_actor

        - `issuer: string`

        - `subject: string`

        - `audience: optional array of string`

        - `ip_address: optional string or null`

        - `user_agent: optional string or null`

      - `FederatedActor object`

        An external identity asserted by a trusted provider — a cloud-provider
        gateway or a customer-registered federation issuer — acting without an
        Anthropic-provisioned account or service account.

        - `type: optional "federated_actor"`

          default: federated_actor

        - `provider: Aws or Azure or Gcp or Oidc`

          - `Aws object`

            Asserting party: the AWS account the organization is bound to.

            - `type: optional "aws"`

              default: aws

            - `account_id: string`

            - `signed_principal: string`

              The AWS-signed ARN of the IAM principal that requested the token.

          - `Azure object`

            Asserting party: the Azure subscription the organization is bound to.

            - `type: optional "azure"`

              default: azure

            - `subscription_id: string`

          - `Gcp object`

            Asserting party: the GCP project the organization is bound to.

            - `type: optional "gcp"`

              default: gcp

            - `project_number: string`

          - `Oidc object`

            Asserting party: a customer-registered OIDC federation issuer.

            - `type: optional "oidc"`

              default: oidc

            - `issuer: optional string or null`

              The federation issuer's URL. Null when the presented credential failed verification.

        - `ip_address: optional string or null`

        - `subject: optional string or null`

          The provider's verified identifier for the caller; its form depends on the provider.

        - `user_agent: optional string or null`

      - `AttestedDeviceActor object`

        An attested mobile device authenticated via Apple App Attest.

        - `type: optional "attested_device_actor"`

          default: attested_device_actor

        - `external_client_id: string`

        - `kid_hash: string`

        - `ip_address: optional string or null`

        - `user_agent: optional string or null`

    - `extension_id: string`

      DXT extension ID

    - `version: string`

      Version string from the manifest

    - `id: optional string`

      Unique identifier for the activity e.g. 'activity_abcd1234'

    - `attestations: optional array of object`

      Legal attestations given with this change, such as "safe_for_phi"; empty when the request carried none.

      - `type: string`

        Attestation type, such as "safe_for_phi" (acceptance of the HIPAA notice shown for the change).

      - `content_hash: string`

        Digest of the legal text that was accepted, identifying its version, as the actor's client reported it (not verified against a known document).

    - `created_at: optional string`

      When this activity occurred.

      format: date-time

    - `organization_id: optional string or null`

      Organization ID this activity is associated with

    - `organization_uuid: optional string or null`

      Organization UUID where the activity occurred. Null when the activity is not tied to an organization (for example, login and logout events or calls to the Compliance API).

  - `DesktopExtensionVersionUploaded object`

    A new version of an existing org-owned desktop extension was uploaded.

    - `type: optional "desktop_extension_version_uploaded"`

      default: desktop_extension_version_uploaded

    - `actor: APIActor or UserActor or UnauthenticatedUserActor or 9 more`

      - `APIActor object`

        - `type: optional "api_actor"`

          default: api_actor

        - `api_key_id: string`

        - `ip_address: string`

        - `user_agent: string`

      - `UserActor object`

        - `type: optional "user_actor"`

          default: user_actor

        - `email_address: string`

          format: email

        - `ip_address: string`

        - `user_agent: string`

        - `user_id: string`

      - `UnauthenticatedUserActor object`

        - `type: optional "unauthenticated_user_actor"`

          default: unauthenticated_user_actor

        - `ip_address: string`

        - `user_agent: string`

        - `unauthenticated_email_address: optional string or null`

          format: email

      - `AnthropicActor object`

        - `type: optional "anthropic_actor"`

          default: anthropic_actor

        - `email_address: optional string or null`

          format: email

      - `SystemActor object`

        Automated background processing performed by Anthropic systems, acting
        without a user or customer credential.

        - `type: optional "system_actor"`

          default: system_actor

        - `service: optional string or null`

          Name of the automated process that performed the action, when known.

      - `AgentActor object`

        An agent acting under its own identity rather than a user's.

        - `type: optional "agent_actor"`

          default: agent_actor

        - `agent_id: string`

          The agent's ID, such as "cagt_01HX...".

      - `AdminAPIKeyActor object`

        - `type: optional "admin_api_key_actor"`

          default: admin_api_key_actor

        - `admin_api_key_id: string`

        - `ip_address: string`

        - `user_agent: string`

      - `ServiceAccountActor object`

        - `type: optional "service_account_actor"`

          default: service_account_actor

        - `ip_address: string`

        - `service_account_id: string`

        - `user_agent: string`

      - `ScimDirectorySyncActor object`

        - `type: optional "scim_directory_sync_actor"`

          default: scim_directory_sync_actor

        - `directory_id: string`

        - `workos_event_id: string`

        - `idp_connection_type: optional string or null`

      - `FederatedIdentityActor object`

        A federated external workload authenticated via a verified OIDC token.

        Carries the verified issuer, subject, and audience claims from the
        presented JWT.

        - `type: optional "federated_identity_actor"`

          default: federated_identity_actor

        - `issuer: string`

        - `subject: string`

        - `audience: optional array of string`

        - `ip_address: optional string or null`

        - `user_agent: optional string or null`

      - `FederatedActor object`

        An external identity asserted by a trusted provider — a cloud-provider
        gateway or a customer-registered federation issuer — acting without an
        Anthropic-provisioned account or service account.

        - `type: optional "federated_actor"`

          default: federated_actor

        - `provider: Aws or Azure or Gcp or Oidc`

          - `Aws object`

            Asserting party: the AWS account the organization is bound to.

            - `type: optional "aws"`

              default: aws

            - `account_id: string`

            - `signed_principal: string`

              The AWS-signed ARN of the IAM principal that requested the token.

          - `Azure object`

            Asserting party: the Azure subscription the organization is bound to.

            - `type: optional "azure"`

              default: azure

            - `subscription_id: string`

          - `Gcp object`

            Asserting party: the GCP project the organization is bound to.

            - `type: optional "gcp"`

              default: gcp

            - `project_number: string`

          - `Oidc object`

            Asserting party: a customer-registered OIDC federation issuer.

            - `type: optional "oidc"`

              default: oidc

            - `issuer: optional string or null`

              The federation issuer's URL. Null when the presented credential failed verification.

        - `ip_address: optional string or null`

        - `subject: optional string or null`

          The provider's verified identifier for the caller; its form depends on the provider.

        - `user_agent: optional string or null`

      - `AttestedDeviceActor object`

        An attested mobile device authenticated via Apple App Attest.

        - `type: optional "attested_device_actor"`

          default: attested_device_actor

        - `external_client_id: string`

        - `kid_hash: string`

        - `ip_address: optional string or null`

        - `user_agent: optional string or null`

    - `extension_id: string`

      DXT extension ID

    - `version: string`

      Version string from the manifest

    - `id: optional string`

      Unique identifier for the activity e.g. 'activity_abcd1234'

    - `attestations: optional array of object`

      Legal attestations given with this change, such as "safe_for_phi"; empty when the request carried none.

      - `type: string`

        Attestation type, such as "safe_for_phi" (acceptance of the HIPAA notice shown for the change).

      - `content_hash: string`

        Digest of the legal text that was accepted, identifying its version, as the actor's client reported it (not verified against a known document).

    - `created_at: optional string`

      When this activity occurred.

      format: date-time

    - `organization_id: optional string or null`

      Organization ID this activity is associated with

    - `organization_uuid: optional string or null`

      Organization UUID where the activity occurred. Null when the activity is not tied to an organization (for example, login and logout events or calls to the Compliance API).

  - `InferenceHooksConfigDeleted object`

    Inference hooks configuration was removed for the organization.

    - `type: optional "inference_hooks_config_deleted"`

      default: inference_hooks_config_deleted

    - `actor: APIActor or UserActor or UnauthenticatedUserActor or 9 more`

      - `APIActor object`

        - `type: optional "api_actor"`

          default: api_actor

        - `api_key_id: string`

        - `ip_address: string`

        - `user_agent: string`

      - `UserActor object`

        - `type: optional "user_actor"`

          default: user_actor

        - `email_address: string`

          format: email

        - `ip_address: string`

        - `user_agent: string`

        - `user_id: string`

      - `UnauthenticatedUserActor object`

        - `type: optional "unauthenticated_user_actor"`

          default: unauthenticated_user_actor

        - `ip_address: string`

        - `user_agent: string`

        - `unauthenticated_email_address: optional string or null`

          format: email

      - `AnthropicActor object`

        - `type: optional "anthropic_actor"`

          default: anthropic_actor

        - `email_address: optional string or null`

          format: email

      - `SystemActor object`

        Automated background processing performed by Anthropic systems, acting
        without a user or customer credential.

        - `type: optional "system_actor"`

          default: system_actor

        - `service: optional string or null`

          Name of the automated process that performed the action, when known.

      - `AgentActor object`

        An agent acting under its own identity rather than a user's.

        - `type: optional "agent_actor"`

          default: agent_actor

        - `agent_id: string`

          The agent's ID, such as "cagt_01HX...".

      - `AdminAPIKeyActor object`

        - `type: optional "admin_api_key_actor"`

          default: admin_api_key_actor

        - `admin_api_key_id: string`

        - `ip_address: string`

        - `user_agent: string`

      - `ServiceAccountActor object`

        - `type: optional "service_account_actor"`

          default: service_account_actor

        - `ip_address: string`

        - `service_account_id: string`

        - `user_agent: string`

      - `ScimDirectorySyncActor object`

        - `type: optional "scim_directory_sync_actor"`

          default: scim_directory_sync_actor

        - `directory_id: string`

        - `workos_event_id: string`

        - `idp_connection_type: optional string or null`

      - `FederatedIdentityActor object`

        A federated external workload authenticated via a verified OIDC token.

        Carries the verified issuer, subject, and audience claims from the
        presented JWT.

        - `type: optional "federated_identity_actor"`

          default: federated_identity_actor

        - `issuer: string`

        - `subject: string`

        - `audience: optional array of string`

        - `ip_address: optional string or null`

        - `user_agent: optional string or null`

      - `FederatedActor object`

        An external identity asserted by a trusted provider — a cloud-provider
        gateway or a customer-registered federation issuer — acting without an
        Anthropic-provisioned account or service account.

        - `type: optional "federated_actor"`

          default: federated_actor

        - `provider: Aws or Azure or Gcp or Oidc`

          - `Aws object`

            Asserting party: the AWS account the organization is bound to.

            - `type: optional "aws"`

              default: aws

            - `account_id: string`

            - `signed_principal: string`

              The AWS-signed ARN of the IAM principal that requested the token.

          - `Azure object`

            Asserting party: the Azure subscription the organization is bound to.

            - `type: optional "azure"`

              default: azure

            - `subscription_id: string`

          - `Gcp object`

            Asserting party: the GCP project the organization is bound to.

            - `type: optional "gcp"`

              default: gcp

            - `project_number: string`

          - `Oidc object`

            Asserting party: a customer-registered OIDC federation issuer.

            - `type: optional "oidc"`

              default: oidc

            - `issuer: optional string or null`

              The federation issuer's URL. Null when the presented credential failed verification.

        - `ip_address: optional string or null`

        - `subject: optional string or null`

          The provider's verified identifier for the caller; its form depends on the provider.

        - `user_agent: optional string or null`

      - `AttestedDeviceActor object`

        An attested mobile device authenticated via Apple App Attest.

        - `type: optional "attested_device_actor"`

          default: attested_device_actor

        - `external_client_id: string`

        - `kid_hash: string`

        - `ip_address: optional string or null`

        - `user_agent: optional string or null`

    - `id: optional string`

      Unique identifier for the activity e.g. 'activity_abcd1234'

    - `created_at: optional string`

      When this activity occurred.

      format: date-time

    - `organization_id: optional string or null`

      Organization ID this activity is associated with

    - `organization_uuid: optional string or null`

      Organization UUID where the activity occurred. Null when the activity is not tied to an organization (for example, login and logout events or calls to the Compliance API).

  - `InferenceHooksConfigUpdated object`

    Inference hooks configuration was created or updated for the organization.

    - `type: optional "inference_hooks_config_updated"`

      default: inference_hooks_config_updated

    - `actor: APIActor or UserActor or UnauthenticatedUserActor or 9 more`

      - `APIActor object`

        - `type: optional "api_actor"`

          default: api_actor

        - `api_key_id: string`

        - `ip_address: string`

        - `user_agent: string`

      - `UserActor object`

        - `type: optional "user_actor"`

          default: user_actor

        - `email_address: string`

          format: email

        - `ip_address: string`

        - `user_agent: string`

        - `user_id: string`

      - `UnauthenticatedUserActor object`

        - `type: optional "unauthenticated_user_actor"`

          default: unauthenticated_user_actor

        - `ip_address: string`

        - `user_agent: string`

        - `unauthenticated_email_address: optional string or null`

          format: email

      - `AnthropicActor object`

        - `type: optional "anthropic_actor"`

          default: anthropic_actor

        - `email_address: optional string or null`

          format: email

      - `SystemActor object`

        Automated background processing performed by Anthropic systems, acting
        without a user or customer credential.

        - `type: optional "system_actor"`

          default: system_actor

        - `service: optional string or null`

          Name of the automated process that performed the action, when known.

      - `AgentActor object`

        An agent acting under its own identity rather than a user's.

        - `type: optional "agent_actor"`

          default: agent_actor

        - `agent_id: string`

          The agent's ID, such as "cagt_01HX...".

      - `AdminAPIKeyActor object`

        - `type: optional "admin_api_key_actor"`

          default: admin_api_key_actor

        - `admin_api_key_id: string`

        - `ip_address: string`

        - `user_agent: string`

      - `ServiceAccountActor object`

        - `type: optional "service_account_actor"`

          default: service_account_actor

        - `ip_address: string`

        - `service_account_id: string`

        - `user_agent: string`

      - `ScimDirectorySyncActor object`

        - `type: optional "scim_directory_sync_actor"`

          default: scim_directory_sync_actor

        - `directory_id: string`

        - `workos_event_id: string`

        - `idp_connection_type: optional string or null`

      - `FederatedIdentityActor object`

        A federated external workload authenticated via a verified OIDC token.

        Carries the verified issuer, subject, and audience claims from the
        presented JWT.

        - `type: optional "federated_identity_actor"`

          default: federated_identity_actor

        - `issuer: string`

        - `subject: string`

        - `audience: optional array of string`

        - `ip_address: optional string or null`

        - `user_agent: optional string or null`

      - `FederatedActor object`

        An external identity asserted by a trusted provider — a cloud-provider
        gateway or a customer-registered federation issuer — acting without an
        Anthropic-provisioned account or service account.

        - `type: optional "federated_actor"`

          default: federated_actor

        - `provider: Aws or Azure or Gcp or Oidc`

          - `Aws object`

            Asserting party: the AWS account the organization is bound to.

            - `type: optional "aws"`

              default: aws

            - `account_id: string`

            - `signed_principal: string`

              The AWS-signed ARN of the IAM principal that requested the token.

          - `Azure object`

            Asserting party: the Azure subscription the organization is bound to.

            - `type: optional "azure"`

              default: azure

            - `subscription_id: string`

          - `Gcp object`

            Asserting party: the GCP project the organization is bound to.

            - `type: optional "gcp"`

              default: gcp

            - `project_number: string`

          - `Oidc object`

            Asserting party: a customer-registered OIDC federation issuer.

            - `type: optional "oidc"`

              default: oidc

            - `issuer: optional string or null`

              The federation issuer's URL. Null when the presented credential failed verification.

        - `ip_address: optional string or null`

        - `subject: optional string or null`

          The provider's verified identifier for the caller; its form depends on the provider.

        - `user_agent: optional string or null`

      - `AttestedDeviceActor object`

        An attested mobile device authenticated via Apple App Attest.

        - `type: optional "attested_device_actor"`

          default: attested_device_actor

        - `external_client_id: string`

        - `kid_hash: string`

        - `ip_address: optional string or null`

        - `user_agent: optional string or null`

    - `enabled: boolean`

      Whether Inference hooks enforcement is enabled after this change.

    - `enforcement_mode: string`

      Whether Inference hooks inspects both prompts and responses (prompt_and_response) or prompts only (prompt_only).

    - `fail_mode: string`

      Whether requests are allowed (fail_open) or blocked (fail_closed) when the Inference hooks endpoint cannot be reached.

    - `final_verdict_timeout_ms: number`

      Milliseconds inference waits for the Inference hooks verdict on the response.

    - `prompt_verdict_timeout_ms: number`

      Milliseconds inference waits for the Inference hooks verdict on the prompt.

    - `webhook_url: string`

      Scheme and host of the endpoint that Inference hooks sends prompts, responses and files or their details to after this change, for example `https://hooks.example.com`; the port, path and query are never included. Empty when the address cannot be shown safely, and on activities recorded before this field was limited to scheme and host.

    - `id: optional string`

      Unique identifier for the activity e.g. 'activity_abcd1234'

    - `allow_files_over_limit: optional boolean or null`

      Whether a file over the size limit is accepted with no file validation, as configured after this change. On a save of these settings, null or absent when the save left the setting out and it is not available to the organization. On the record written when the organization's Inference hooks setting was turned on, which sets enabled to false: null or absent unless file validation was on.

    - `created_at: optional string`

      When this activity occurred.

      format: date-time

    - `deny_message: optional string or null`

      Administrator-written text shown to users at the end of the error message when a request is blocked by the organization's Inference hooks policy, as configured after this change. Null when the built-in default message is in effect; an empty string when the administrator configured an empty message, in which case no text is appended.

    - `deny_message_enabled: optional boolean or null`

      Whether the organization has the appended deny message turned on, as configured after this change. When on, the administrator-written message (or the built-in default, when none is configured) is appended to the error users see when a request is blocked by the organization's Inference hooks policy; no text is appended when the administrator-written message is empty, or when this is off.

    - `extra_header_names: optional array of string or null`

      Names of the custom HTTP headers attached to every Inference hooks request after this change, or null when this update did not change headers. Header values are write-only and are not recorded.

    - `file_upload_max_bytes: optional number or null`

      Size limit of file validation, in bytes, as configured after this change. On a save of these settings, null or absent when the save left the setting out and it is not available to the organization. On the record written when the organization's Inference hooks setting was turned on, which sets enabled to false: null or absent unless file validation was on.

    - `file_upload_verdict_timeout_ms: optional number or null`

      Milliseconds a file upload waits for the Inference hooks verdict, as configured after this change. On a save of these settings, null or absent when the save left the setting out and it is not available to the organization. On the record written when the organization's Inference hooks setting was turned on, which sets enabled to false: null or absent unless file validation was on.

    - `organization_id: optional string or null`

      Organization ID this activity is associated with

    - `organization_uuid: optional string or null`

      Organization UUID where the activity occurred. Null when the activity is not tied to an organization (for example, login and logout events or calls to the Compliance API).

    - `rbac_inclusion_enabled: optional boolean or null`

      Whether Inference hooks apply only to members whose role grants the Inference hooks inspection permission, as configured after this change. Null means the setting is off: either nothing has been saved for it, or it is not available to the organization. When on, requests from members whose roles do not grant that permission are not sent to the organization's endpoint. Only a custom role that this permission was added to grants it; setting a role's "Capability access" to "All capabilities" or "All generally available" does not grant it. Members on one of the organization's built-in roles (such as User, Admin, or Owner) rather than a custom role never have this permission. Requests not tied to a member, such as those made with an API key, are not sent either, and neither are requests from Claude in Slack conversations.

    - `reset_circuit_breaker: optional boolean or null`

      Whether this update carried an explicit request to clear the circuit breaker. A tripped breaker otherwise survives configuration updates; it also clears whenever an update enables enforcement.

    - `rollout_percentage: optional number or null`

      Percentage of requests and uploads (0-100) inspected by Inference hooks after this change, or null when this update did not change it. 0 disables inspection.

    - `send_file_content: optional boolean or null`

      Whether the organization's endpoint gets file content as well as metadata, as configured after this change. On a save of these settings, null or absent when the save left the setting out and it is not available to the organization. On the record written when the organization's Inference hooks setting was turned on, which sets enabled to false: null or absent unless file validation was on.

    - `shadow_mode: optional boolean or null`

      Whether the organization's Inference hooks run in shadow mode after this change, or null when this update did not change it. In shadow mode, prompts and files or their details are still sent to the organization's endpoint, but no verdict blocks a request or an upload.

    - `validate_file_uploads: optional boolean or null`

      Whether Inference hooks validate file uploads, as configured after this change. On a save of these settings, null or absent when the save left the setting out and it is not available to the organization. On the record written when the organization's Inference hooks setting was turned on, which sets enabled to false: null or absent unless file validation was on.

    - `validate_prompts: optional boolean or null`

      Whether Inference hooks validate prompts and tool calls, as configured after this change. When off, prompts and tool calls are not sent to the organization's endpoint. On a save of these settings, null or absent when all of these hold: the save left the setting out, prompt validation is on, and the setting is not available to the organization. On the record written when the organization's Inference hooks setting was turned on, which sets enabled to false: null or absent unless prompt validation was off or file validation was on.

    - `validate_tool_calls: optional boolean or null`

      Whether Inference hooks validate tool calls, as configured after this change. Null means tool calls are not validated: either nothing has been saved for this setting, as in a configuration created before the setting became available, or the setting is not yet available to the organization. A configuration created once the setting is available starts with it on by default. When on, tool calls the model requests are also sent to the organization's endpoint before they run, and its verdict is applied as it is for prompts.

    - `webhook_url_changed: optional boolean or null`

      Whether this update changed the endpoint address, including a port, path or query that webhook_url does not show. Null or absent on the record written when the organization's Inference hooks setting was turned on, which sets enabled to false and changes no address, and on activities recorded before this field was set on every save.

  - `InferenceHooksSigningSecretGenerated object`

    A request signing secret was generated for the organization's Inference hooks configuration.

    - `type: optional "inference_hooks_signing_secret_generated"`

      default: inference_hooks_signing_secret_generated

    - `actor: APIActor or UserActor or UnauthenticatedUserActor or 9 more`

      - `APIActor object`

        - `type: optional "api_actor"`

          default: api_actor

        - `api_key_id: string`

        - `ip_address: string`

        - `user_agent: string`

      - `UserActor object`

        - `type: optional "user_actor"`

          default: user_actor

        - `email_address: string`

          format: email

        - `ip_address: string`

        - `user_agent: string`

        - `user_id: string`

      - `UnauthenticatedUserActor object`

        - `type: optional "unauthenticated_user_actor"`

          default: unauthenticated_user_actor

        - `ip_address: string`

        - `user_agent: string`

        - `unauthenticated_email_address: optional string or null`

          format: email

      - `AnthropicActor object`

        - `type: optional "anthropic_actor"`

          default: anthropic_actor

        - `email_address: optional string or null`

          format: email

      - `SystemActor object`

        Automated background processing performed by Anthropic systems, acting
        without a user or customer credential.

        - `type: optional "system_actor"`

          default: system_actor

        - `service: optional string or null`

          Name of the automated process that performed the action, when known.

      - `AgentActor object`

        An agent acting under its own identity rather than a user's.

        - `type: optional "agent_actor"`

          default: agent_actor

        - `agent_id: string`

          The agent's ID, such as "cagt_01HX...".

      - `AdminAPIKeyActor object`

        - `type: optional "admin_api_key_actor"`

          default: admin_api_key_actor

        - `admin_api_key_id: string`

        - `ip_address: string`

        - `user_agent: string`

      - `ServiceAccountActor object`

        - `type: optional "service_account_actor"`

          default: service_account_actor

        - `ip_address: string`

        - `service_account_id: string`

        - `user_agent: string`

      - `ScimDirectorySyncActor object`

        - `type: optional "scim_directory_sync_actor"`

          default: scim_directory_sync_actor

        - `directory_id: string`

        - `workos_event_id: string`

        - `idp_connection_type: optional string or null`

      - `FederatedIdentityActor object`

        A federated external workload authenticated via a verified OIDC token.

        Carries the verified issuer, subject, and audience claims from the
        presented JWT.

        - `type: optional "federated_identity_actor"`

          default: federated_identity_actor

        - `issuer: string`

        - `subject: string`

        - `audience: optional array of string`

        - `ip_address: optional string or null`

        - `user_agent: optional string or null`

      - `FederatedActor object`

        An external identity asserted by a trusted provider — a cloud-provider
        gateway or a customer-registered federation issuer — acting without an
        Anthropic-provisioned account or service account.

        - `type: optional "federated_actor"`

          default: federated_actor

        - `provider: Aws or Azure or Gcp or Oidc`

          - `Aws object`

            Asserting party: the AWS account the organization is bound to.

            - `type: optional "aws"`

              default: aws

            - `account_id: string`

            - `signed_principal: string`

              The AWS-signed ARN of the IAM principal that requested the token.

          - `Azure object`

            Asserting party: the Azure subscription the organization is bound to.

            - `type: optional "azure"`

              default: azure

            - `subscription_id: string`

          - `Gcp object`

            Asserting party: the GCP project the organization is bound to.

            - `type: optional "gcp"`

              default: gcp

            - `project_number: string`

          - `Oidc object`

            Asserting party: a customer-registered OIDC federation issuer.

            - `type: optional "oidc"`

              default: oidc

            - `issuer: optional string or null`

              The federation issuer's URL. Null when the presented credential failed verification.

        - `ip_address: optional string or null`

        - `subject: optional string or null`

          The provider's verified identifier for the caller; its form depends on the provider.

        - `user_agent: optional string or null`

      - `AttestedDeviceActor object`

        An attested mobile device authenticated via Apple App Attest.

        - `type: optional "attested_device_actor"`

          default: attested_device_actor

        - `external_client_id: string`

        - `kid_hash: string`

        - `ip_address: optional string or null`

        - `user_agent: optional string or null`

    - `rotated: boolean`

      Whether this generation replaced an existing signing secret (true) or created the organization's first one (false). Replacing a secret invalidates the previous one immediately.

    - `id: optional string`

      Unique identifier for the activity e.g. 'activity_abcd1234'

    - `created_at: optional string`

      When this activity occurred.

      format: date-time

    - `organization_id: optional string or null`

      Organization ID this activity is associated with

    - `organization_uuid: optional string or null`

      Organization UUID where the activity occurred. Null when the activity is not tied to an organization (for example, login and logout events or calls to the Compliance API).

  - `DomainClaimCancelled object`

    A pending domain claim was cancelled before it took effect, so the personal accounts on the claimed domains will no longer be migrated or deactivated at its deadline.

    - `type: optional "domain_claim_cancelled"`

      default: domain_claim_cancelled

    - `actor: APIActor or UserActor or UnauthenticatedUserActor or 9 more`

      - `APIActor object`

        - `type: optional "api_actor"`

          default: api_actor

        - `api_key_id: string`

        - `ip_address: string`

        - `user_agent: string`

      - `UserActor object`

        - `type: optional "user_actor"`

          default: user_actor

        - `email_address: string`

          format: email

        - `ip_address: string`

        - `user_agent: string`

        - `user_id: string`

      - `UnauthenticatedUserActor object`

        - `type: optional "unauthenticated_user_actor"`

          default: unauthenticated_user_actor

        - `ip_address: string`

        - `user_agent: string`

        - `unauthenticated_email_address: optional string or null`

          format: email

      - `AnthropicActor object`

        - `type: optional "anthropic_actor"`

          default: anthropic_actor

        - `email_address: optional string or null`

          format: email

      - `SystemActor object`

        Automated background processing performed by Anthropic systems, acting
        without a user or customer credential.

        - `type: optional "system_actor"`

          default: system_actor

        - `service: optional string or null`

          Name of the automated process that performed the action, when known.

      - `AgentActor object`

        An agent acting under its own identity rather than a user's.

        - `type: optional "agent_actor"`

          default: agent_actor

        - `agent_id: string`

          The agent's ID, such as "cagt_01HX...".

      - `AdminAPIKeyActor object`

        - `type: optional "admin_api_key_actor"`

          default: admin_api_key_actor

        - `admin_api_key_id: string`

        - `ip_address: string`

        - `user_agent: string`

      - `ServiceAccountActor object`

        - `type: optional "service_account_actor"`

          default: service_account_actor

        - `ip_address: string`

        - `service_account_id: string`

        - `user_agent: string`

      - `ScimDirectorySyncActor object`

        - `type: optional "scim_directory_sync_actor"`

          default: scim_directory_sync_actor

        - `directory_id: string`

        - `workos_event_id: string`

        - `idp_connection_type: optional string or null`

      - `FederatedIdentityActor object`

        A federated external workload authenticated via a verified OIDC token.

        Carries the verified issuer, subject, and audience claims from the
        presented JWT.

        - `type: optional "federated_identity_actor"`

          default: federated_identity_actor

        - `issuer: string`

        - `subject: string`

        - `audience: optional array of string`

        - `ip_address: optional string or null`

        - `user_agent: optional string or null`

      - `FederatedActor object`

        An external identity asserted by a trusted provider — a cloud-provider
        gateway or a customer-registered federation issuer — acting without an
        Anthropic-provisioned account or service account.

        - `type: optional "federated_actor"`

          default: federated_actor

        - `provider: Aws or Azure or Gcp or Oidc`

          - `Aws object`

            Asserting party: the AWS account the organization is bound to.

            - `type: optional "aws"`

              default: aws

            - `account_id: string`

            - `signed_principal: string`

              The AWS-signed ARN of the IAM principal that requested the token.

          - `Azure object`

            Asserting party: the Azure subscription the organization is bound to.

            - `type: optional "azure"`

              default: azure

            - `subscription_id: string`

          - `Gcp object`

            Asserting party: the GCP project the organization is bound to.

            - `type: optional "gcp"`

              default: gcp

            - `project_number: string`

          - `Oidc object`

            Asserting party: a customer-registered OIDC federation issuer.

            - `type: optional "oidc"`

              default: oidc

            - `issuer: optional string or null`

              The federation issuer's URL. Null when the presented credential failed verification.

        - `ip_address: optional string or null`

        - `subject: optional string or null`

          The provider's verified identifier for the caller; its form depends on the provider.

        - `user_agent: optional string or null`

      - `AttestedDeviceActor object`

        An attested mobile device authenticated via Apple App Attest.

        - `type: optional "attested_device_actor"`

          default: attested_device_actor

        - `external_client_id: string`

        - `kid_hash: string`

        - `ip_address: optional string or null`

        - `user_agent: optional string or null`

    - `domain_claim_id: string`

      The domain claim that was cancelled, e.g. "dclm_01Ab...".

    - `id: optional string`

      Unique identifier for the activity e.g. 'activity_abcd1234'

    - `created_at: optional string`

      When this activity occurred.

      format: date-time

    - `organization_id: optional string or null`

      Organization ID this activity is associated with

    - `organization_uuid: optional string or null`

      Organization UUID where the activity occurred. Null when the activity is not tied to an organization (for example, login and logout events or calls to the Compliance API).

  - `DomainClaimDeadlineUpdated object`

    The migration deadline of a pending domain claim was moved to a later or an earlier date by Anthropic staff or an automated process.

    - `type: optional "domain_claim_deadline_updated"`

      default: domain_claim_deadline_updated

    - `action: "extended" or "shortened" or "unspecified"`

      Whether the deadline was extended (moved later) or shortened (moved earlier).

      - `"extended"`

      - `"shortened"`

      - `"unspecified"`

    - `actor: APIActor or UserActor or UnauthenticatedUserActor or 9 more`

      - `APIActor object`

        - `type: optional "api_actor"`

          default: api_actor

        - `api_key_id: string`

        - `ip_address: string`

        - `user_agent: string`

      - `UserActor object`

        - `type: optional "user_actor"`

          default: user_actor

        - `email_address: string`

          format: email

        - `ip_address: string`

        - `user_agent: string`

        - `user_id: string`

      - `UnauthenticatedUserActor object`

        - `type: optional "unauthenticated_user_actor"`

          default: unauthenticated_user_actor

        - `ip_address: string`

        - `user_agent: string`

        - `unauthenticated_email_address: optional string or null`

          format: email

      - `AnthropicActor object`

        - `type: optional "anthropic_actor"`

          default: anthropic_actor

        - `email_address: optional string or null`

          format: email

      - `SystemActor object`

        Automated background processing performed by Anthropic systems, acting
        without a user or customer credential.

        - `type: optional "system_actor"`

          default: system_actor

        - `service: optional string or null`

          Name of the automated process that performed the action, when known.

      - `AgentActor object`

        An agent acting under its own identity rather than a user's.

        - `type: optional "agent_actor"`

          default: agent_actor

        - `agent_id: string`

          The agent's ID, such as "cagt_01HX...".

      - `AdminAPIKeyActor object`

        - `type: optional "admin_api_key_actor"`

          default: admin_api_key_actor

        - `admin_api_key_id: string`

        - `ip_address: string`

        - `user_agent: string`

      - `ServiceAccountActor object`

        - `type: optional "service_account_actor"`

          default: service_account_actor

        - `ip_address: string`

        - `service_account_id: string`

        - `user_agent: string`

      - `ScimDirectorySyncActor object`

        - `type: optional "scim_directory_sync_actor"`

          default: scim_directory_sync_actor

        - `directory_id: string`

        - `workos_event_id: string`

        - `idp_connection_type: optional string or null`

      - `FederatedIdentityActor object`

        A federated external workload authenticated via a verified OIDC token.

        Carries the verified issuer, subject, and audience claims from the
        presented JWT.

        - `type: optional "federated_identity_actor"`

          default: federated_identity_actor

        - `issuer: string`

        - `subject: string`

        - `audience: optional array of string`

        - `ip_address: optional string or null`

        - `user_agent: optional string or null`

      - `FederatedActor object`

        An external identity asserted by a trusted provider — a cloud-provider
        gateway or a customer-registered federation issuer — acting without an
        Anthropic-provisioned account or service account.

        - `type: optional "federated_actor"`

          default: federated_actor

        - `provider: Aws or Azure or Gcp or Oidc`

          - `Aws object`

            Asserting party: the AWS account the organization is bound to.

            - `type: optional "aws"`

              default: aws

            - `account_id: string`

            - `signed_principal: string`

              The AWS-signed ARN of the IAM principal that requested the token.

          - `Azure object`

            Asserting party: the Azure subscription the organization is bound to.

            - `type: optional "azure"`

              default: azure

            - `subscription_id: string`

          - `Gcp object`

            Asserting party: the GCP project the organization is bound to.

            - `type: optional "gcp"`

              default: gcp

            - `project_number: string`

          - `Oidc object`

            Asserting party: a customer-registered OIDC federation issuer.

            - `type: optional "oidc"`

              default: oidc

            - `issuer: optional string or null`

              The federation issuer's URL. Null when the presented credential failed verification.

        - `ip_address: optional string or null`

        - `subject: optional string or null`

          The provider's verified identifier for the caller; its form depends on the provider.

        - `user_agent: optional string or null`

      - `AttestedDeviceActor object`

        An attested mobile device authenticated via Apple App Attest.

        - `type: optional "attested_device_actor"`

          default: attested_device_actor

        - `external_client_id: string`

        - `kid_hash: string`

        - `ip_address: optional string or null`

        - `user_agent: optional string or null`

    - `domain_claim_id: string`

      The domain claim whose deadline was moved, e.g. "dclm_01Ab...".

    - `id: optional string`

      Unique identifier for the activity e.g. 'activity_abcd1234'

    - `created_at: optional string`

      When this activity occurred.

      format: date-time

    - `deadline_at: optional string or null`

      The deadline after the change.

      format: date-time

    - `organization_id: optional string or null`

      Organization ID this activity is associated with

    - `organization_uuid: optional string or null`

      Organization UUID where the activity occurred. Null when the activity is not tied to an organization (for example, login and logout events or calls to the Compliance API).

    - `previous_deadline_at: optional string or null`

      The deadline before the change.

      format: date-time

  - `DomainClaimInitiated object`

    Domain capture claim initiated over personal accounts on verified domains.

    - `type: optional "domain_claim_initiated"`

      default: domain_claim_initiated

    - `actor: APIActor or UserActor or UnauthenticatedUserActor or 9 more`

      - `APIActor object`

        - `type: optional "api_actor"`

          default: api_actor

        - `api_key_id: string`

        - `ip_address: string`

        - `user_agent: string`

      - `UserActor object`

        - `type: optional "user_actor"`

          default: user_actor

        - `email_address: string`

          format: email

        - `ip_address: string`

        - `user_agent: string`

        - `user_id: string`

      - `UnauthenticatedUserActor object`

        - `type: optional "unauthenticated_user_actor"`

          default: unauthenticated_user_actor

        - `ip_address: string`

        - `user_agent: string`

        - `unauthenticated_email_address: optional string or null`

          format: email

      - `AnthropicActor object`

        - `type: optional "anthropic_actor"`

          default: anthropic_actor

        - `email_address: optional string or null`

          format: email

      - `SystemActor object`

        Automated background processing performed by Anthropic systems, acting
        without a user or customer credential.

        - `type: optional "system_actor"`

          default: system_actor

        - `service: optional string or null`

          Name of the automated process that performed the action, when known.

      - `AgentActor object`

        An agent acting under its own identity rather than a user's.

        - `type: optional "agent_actor"`

          default: agent_actor

        - `agent_id: string`

          The agent's ID, such as "cagt_01HX...".

      - `AdminAPIKeyActor object`

        - `type: optional "admin_api_key_actor"`

          default: admin_api_key_actor

        - `admin_api_key_id: string`

        - `ip_address: string`

        - `user_agent: string`

      - `ServiceAccountActor object`

        - `type: optional "service_account_actor"`

          default: service_account_actor

        - `ip_address: string`

        - `service_account_id: string`

        - `user_agent: string`

      - `ScimDirectorySyncActor object`

        - `type: optional "scim_directory_sync_actor"`

          default: scim_directory_sync_actor

        - `directory_id: string`

        - `workos_event_id: string`

        - `idp_connection_type: optional string or null`

      - `FederatedIdentityActor object`

        A federated external workload authenticated via a verified OIDC token.

        Carries the verified issuer, subject, and audience claims from the
        presented JWT.

        - `type: optional "federated_identity_actor"`

          default: federated_identity_actor

        - `issuer: string`

        - `subject: string`

        - `audience: optional array of string`

        - `ip_address: optional string or null`

        - `user_agent: optional string or null`

      - `FederatedActor object`

        An external identity asserted by a trusted provider — a cloud-provider
        gateway or a customer-registered federation issuer — acting without an
        Anthropic-provisioned account or service account.

        - `type: optional "federated_actor"`

          default: federated_actor

        - `provider: Aws or Azure or Gcp or Oidc`

          - `Aws object`

            Asserting party: the AWS account the organization is bound to.

            - `type: optional "aws"`

              default: aws

            - `account_id: string`

            - `signed_principal: string`

              The AWS-signed ARN of the IAM principal that requested the token.

          - `Azure object`

            Asserting party: the Azure subscription the organization is bound to.

            - `type: optional "azure"`

              default: azure

            - `subscription_id: string`

          - `Gcp object`

            Asserting party: the GCP project the organization is bound to.

            - `type: optional "gcp"`

              default: gcp

            - `project_number: string`

          - `Oidc object`

            Asserting party: a customer-registered OIDC federation issuer.

            - `type: optional "oidc"`

              default: oidc

            - `issuer: optional string or null`

              The federation issuer's URL. Null when the presented credential failed verification.

        - `ip_address: optional string or null`

        - `subject: optional string or null`

          The provider's verified identifier for the caller; its form depends on the provider.

        - `user_agent: optional string or null`

      - `AttestedDeviceActor object`

        An attested mobile device authenticated via Apple App Attest.

        - `type: optional "attested_device_actor"`

          default: attested_device_actor

        - `external_client_id: string`

        - `kid_hash: string`

        - `ip_address: optional string or null`

        - `user_agent: optional string or null`

    - `id: optional string`

      Unique identifier for the activity e.g. 'activity_abcd1234'

    - `created_at: optional string`

      When this activity occurred.

      format: date-time

    - `organization_id: optional string or null`

      Organization ID this activity is associated with

    - `organization_uuid: optional string or null`

      Organization UUID where the activity occurred. Null when the activity is not tied to an organization (for example, login and logout events or calls to the Compliance API).

  - `EndUserInviteRequested object`

    Non-admin member submitted an invite request for a new org member.

    - `type: optional "end_user_invite_requested"`

      default: end_user_invite_requested

    - `actor: APIActor or UserActor or UnauthenticatedUserActor or 9 more`

      - `APIActor object`

        - `type: optional "api_actor"`

          default: api_actor

        - `api_key_id: string`

        - `ip_address: string`

        - `user_agent: string`

      - `UserActor object`

        - `type: optional "user_actor"`

          default: user_actor

        - `email_address: string`

          format: email

        - `ip_address: string`

        - `user_agent: string`

        - `user_id: string`

      - `UnauthenticatedUserActor object`

        - `type: optional "unauthenticated_user_actor"`

          default: unauthenticated_user_actor

        - `ip_address: string`

        - `user_agent: string`

        - `unauthenticated_email_address: optional string or null`

          format: email

      - `AnthropicActor object`

        - `type: optional "anthropic_actor"`

          default: anthropic_actor

        - `email_address: optional string or null`

          format: email

      - `SystemActor object`

        Automated background processing performed by Anthropic systems, acting
        without a user or customer credential.

        - `type: optional "system_actor"`

          default: system_actor

        - `service: optional string or null`

          Name of the automated process that performed the action, when known.

      - `AgentActor object`

        An agent acting under its own identity rather than a user's.

        - `type: optional "agent_actor"`

          default: agent_actor

        - `agent_id: string`

          The agent's ID, such as "cagt_01HX...".

      - `AdminAPIKeyActor object`

        - `type: optional "admin_api_key_actor"`

          default: admin_api_key_actor

        - `admin_api_key_id: string`

        - `ip_address: string`

        - `user_agent: string`

      - `ServiceAccountActor object`

        - `type: optional "service_account_actor"`

          default: service_account_actor

        - `ip_address: string`

        - `service_account_id: string`

        - `user_agent: string`

      - `ScimDirectorySyncActor object`

        - `type: optional "scim_directory_sync_actor"`

          default: scim_directory_sync_actor

        - `directory_id: string`

        - `workos_event_id: string`

        - `idp_connection_type: optional string or null`

      - `FederatedIdentityActor object`

        A federated external workload authenticated via a verified OIDC token.

        Carries the verified issuer, subject, and audience claims from the
        presented JWT.

        - `type: optional "federated_identity_actor"`

          default: federated_identity_actor

        - `issuer: string`

        - `subject: string`

        - `audience: optional array of string`

        - `ip_address: optional string or null`

        - `user_agent: optional string or null`

      - `FederatedActor object`

        An external identity asserted by a trusted provider — a cloud-provider
        gateway or a customer-registered federation issuer — acting without an
        Anthropic-provisioned account or service account.

        - `type: optional "federated_actor"`

          default: federated_actor

        - `provider: Aws or Azure or Gcp or Oidc`

          - `Aws object`

            Asserting party: the AWS account the organization is bound to.

            - `type: optional "aws"`

              default: aws

            - `account_id: string`

            - `signed_principal: string`

              The AWS-signed ARN of the IAM principal that requested the token.

          - `Azure object`

            Asserting party: the Azure subscription the organization is bound to.

            - `type: optional "azure"`

              default: azure

            - `subscription_id: string`

          - `Gcp object`

            Asserting party: the GCP project the organization is bound to.

            - `type: optional "gcp"`

              default: gcp

            - `project_number: string`

          - `Oidc object`

            Asserting party: a customer-registered OIDC federation issuer.

            - `type: optional "oidc"`

              default: oidc

            - `issuer: optional string or null`

              The federation issuer's URL. Null when the presented credential failed verification.

        - `ip_address: optional string or null`

        - `subject: optional string or null`

          The provider's verified identifier for the caller; its form depends on the provider.

        - `user_agent: optional string or null`

      - `AttestedDeviceActor object`

        An attested mobile device authenticated via Apple App Attest.

        - `type: optional "attested_device_actor"`

          default: attested_device_actor

        - `external_client_id: string`

        - `kid_hash: string`

        - `ip_address: optional string or null`

        - `user_agent: optional string or null`

    - `invitee_email: string`

    - `id: optional string`

      Unique identifier for the activity e.g. 'activity_abcd1234'

    - `created_at: optional string`

      When this activity occurred.

      format: date-time

    - `organization_id: optional string or null`

      Organization ID this activity is associated with

    - `organization_uuid: optional string or null`

      Organization UUID where the activity occurred. Null when the activity is not tied to an organization (for example, login and logout events or calls to the Compliance API).

  - `EnvironmentArchived object`

    An environment was archived.

    - `type: optional "environment_archived"`

      default: environment_archived

    - `actor: APIActor or UserActor or UnauthenticatedUserActor or 9 more`

      - `APIActor object`

        - `type: optional "api_actor"`

          default: api_actor

        - `api_key_id: string`

        - `ip_address: string`

        - `user_agent: string`

      - `UserActor object`

        - `type: optional "user_actor"`

          default: user_actor

        - `email_address: string`

          format: email

        - `ip_address: string`

        - `user_agent: string`

        - `user_id: string`

      - `UnauthenticatedUserActor object`

        - `type: optional "unauthenticated_user_actor"`

          default: unauthenticated_user_actor

        - `ip_address: string`

        - `user_agent: string`

        - `unauthenticated_email_address: optional string or null`

          format: email

      - `AnthropicActor object`

        - `type: optional "anthropic_actor"`

          default: anthropic_actor

        - `email_address: optional string or null`

          format: email

      - `SystemActor object`

        Automated background processing performed by Anthropic systems, acting
        without a user or customer credential.

        - `type: optional "system_actor"`

          default: system_actor

        - `service: optional string or null`

          Name of the automated process that performed the action, when known.

      - `AgentActor object`

        An agent acting under its own identity rather than a user's.

        - `type: optional "agent_actor"`

          default: agent_actor

        - `agent_id: string`

          The agent's ID, such as "cagt_01HX...".

      - `AdminAPIKeyActor object`

        - `type: optional "admin_api_key_actor"`

          default: admin_api_key_actor

        - `admin_api_key_id: string`

        - `ip_address: string`

        - `user_agent: string`

      - `ServiceAccountActor object`

        - `type: optional "service_account_actor"`

          default: service_account_actor

        - `ip_address: string`

        - `service_account_id: string`

        - `user_agent: string`

      - `ScimDirectorySyncActor object`

        - `type: optional "scim_directory_sync_actor"`

          default: scim_directory_sync_actor

        - `directory_id: string`

        - `workos_event_id: string`

        - `idp_connection_type: optional string or null`

      - `FederatedIdentityActor object`

        A federated external workload authenticated via a verified OIDC token.

        Carries the verified issuer, subject, and audience claims from the
        presented JWT.

        - `type: optional "federated_identity_actor"`

          default: federated_identity_actor

        - `issuer: string`

        - `subject: string`

        - `audience: optional array of string`

        - `ip_address: optional string or null`

        - `user_agent: optional string or null`

      - `FederatedActor object`

        An external identity asserted by a trusted provider — a cloud-provider
        gateway or a customer-registered federation issuer — acting without an
        Anthropic-provisioned account or service account.

        - `type: optional "federated_actor"`

          default: federated_actor

        - `provider: Aws or Azure or Gcp or Oidc`

          - `Aws object`

            Asserting party: the AWS account the organization is bound to.

            - `type: optional "aws"`

              default: aws

            - `account_id: string`

            - `signed_principal: string`

              The AWS-signed ARN of the IAM principal that requested the token.

          - `Azure object`

            Asserting party: the Azure subscription the organization is bound to.

            - `type: optional "azure"`

              default: azure

            - `subscription_id: string`

          - `Gcp object`

            Asserting party: the GCP project the organization is bound to.

            - `type: optional "gcp"`

              default: gcp

            - `project_number: string`

          - `Oidc object`

            Asserting party: a customer-registered OIDC federation issuer.

            - `type: optional "oidc"`

              default: oidc

            - `issuer: optional string or null`

              The federation issuer's URL. Null when the presented credential failed verification.

        - `ip_address: optional string or null`

        - `subject: optional string or null`

          The provider's verified identifier for the caller; its form depends on the provider.

        - `user_agent: optional string or null`

      - `AttestedDeviceActor object`

        An attested mobile device authenticated via Apple App Attest.

        - `type: optional "attested_device_actor"`

          default: attested_device_actor

        - `external_client_id: string`

        - `kid_hash: string`

        - `ip_address: optional string or null`

        - `user_agent: optional string or null`

    - `environment_id: string`

      Tagged ID of the archived environment

    - `id: optional string`

      Unique identifier for the activity e.g. 'activity_abcd1234'

    - `created_at: optional string`

      When this activity occurred.

      format: date-time

    - `organization_id: optional string or null`

      Organization ID this activity is associated with

    - `organization_uuid: optional string or null`

      Organization UUID where the activity occurred. Null when the activity is not tied to an organization (for example, login and logout events or calls to the Compliance API).

  - `EnvironmentCreated object`

    An environment was created.

    - `type: optional "environment_created"`

      default: environment_created

    - `actor: APIActor or UserActor or UnauthenticatedUserActor or 9 more`

      - `APIActor object`

        - `type: optional "api_actor"`

          default: api_actor

        - `api_key_id: string`

        - `ip_address: string`

        - `user_agent: string`

      - `UserActor object`

        - `type: optional "user_actor"`

          default: user_actor

        - `email_address: string`

          format: email

        - `ip_address: string`

        - `user_agent: string`

        - `user_id: string`

      - `UnauthenticatedUserActor object`

        - `type: optional "unauthenticated_user_actor"`

          default: unauthenticated_user_actor

        - `ip_address: string`

        - `user_agent: string`

        - `unauthenticated_email_address: optional string or null`

          format: email

      - `AnthropicActor object`

        - `type: optional "anthropic_actor"`

          default: anthropic_actor

        - `email_address: optional string or null`

          format: email

      - `SystemActor object`

        Automated background processing performed by Anthropic systems, acting
        without a user or customer credential.

        - `type: optional "system_actor"`

          default: system_actor

        - `service: optional string or null`

          Name of the automated process that performed the action, when known.

      - `AgentActor object`

        An agent acting under its own identity rather than a user's.

        - `type: optional "agent_actor"`

          default: agent_actor

        - `agent_id: string`

          The agent's ID, such as "cagt_01HX...".

      - `AdminAPIKeyActor object`

        - `type: optional "admin_api_key_actor"`

          default: admin_api_key_actor

        - `admin_api_key_id: string`

        - `ip_address: string`

        - `user_agent: string`

      - `ServiceAccountActor object`

        - `type: optional "service_account_actor"`

          default: service_account_actor

        - `ip_address: string`

        - `service_account_id: string`

        - `user_agent: string`

      - `ScimDirectorySyncActor object`

        - `type: optional "scim_directory_sync_actor"`

          default: scim_directory_sync_actor

        - `directory_id: string`

        - `workos_event_id: string`

        - `idp_connection_type: optional string or null`

      - `FederatedIdentityActor object`

        A federated external workload authenticated via a verified OIDC token.

        Carries the verified issuer, subject, and audience claims from the
        presented JWT.

        - `type: optional "federated_identity_actor"`

          default: federated_identity_actor

        - `issuer: string`

        - `subject: string`

        - `audience: optional array of string`

        - `ip_address: optional string or null`

        - `user_agent: optional string or null`

      - `FederatedActor object`

        An external identity asserted by a trusted provider — a cloud-provider
        gateway or a customer-registered federation issuer — acting without an
        Anthropic-provisioned account or service account.

        - `type: optional "federated_actor"`

          default: federated_actor

        - `provider: Aws or Azure or Gcp or Oidc`

          - `Aws object`

            Asserting party: the AWS account the organization is bound to.

            - `type: optional "aws"`

              default: aws

            - `account_id: string`

            - `signed_principal: string`

              The AWS-signed ARN of the IAM principal that requested the token.

          - `Azure object`

            Asserting party: the Azure subscription the organization is bound to.

            - `type: optional "azure"`

              default: azure

            - `subscription_id: string`

          - `Gcp object`

            Asserting party: the GCP project the organization is bound to.

            - `type: optional "gcp"`

              default: gcp

            - `project_number: string`

          - `Oidc object`

            Asserting party: a customer-registered OIDC federation issuer.

            - `type: optional "oidc"`

              default: oidc

            - `issuer: optional string or null`

              The federation issuer's URL. Null when the presented credential failed verification.

        - `ip_address: optional string or null`

        - `subject: optional string or null`

          The provider's verified identifier for the caller; its form depends on the provider.

        - `user_agent: optional string or null`

      - `AttestedDeviceActor object`

        An attested mobile device authenticated via Apple App Attest.

        - `type: optional "attested_device_actor"`

          default: attested_device_actor

        - `external_client_id: string`

        - `kid_hash: string`

        - `ip_address: optional string or null`

        - `user_agent: optional string or null`

    - `config: AnthropicCloud or Byoc or Bridge`

      Summary of the configuration the environment was created with

      - `AnthropicCloud object`

        An environment hosted by Anthropic (type `cloud` in the Claude API, a cloud environment in Claude Code): its networking mode, the size of its host allowlist, the size and SHA-256 digest of its init script, and how many environment variables and packages it sets.

        - `type: optional "anthropic_cloud"`

          default: anthropic_cloud

        - `networking_type: "custom_only" or "limited" or "package_managers_and_custom" or 2 more`

          Networking mode. Older records may say `package_managers_and_custom` or `custom_only`, earlier forms of `limited`.

          - `"custom_only"`

          - `"limited"`

          - `"package_managers_and_custom"`

          - `"unrestricted"`

          - `"unspecified"`

        - `init_script_sha256: optional string or null`

          SHA-256 digest (lowercase hex) of the init script's UTF-8 bytes; the digest of the empty string when no script is set. Lets an auditor match the event to the live script; the script itself is never recorded. May be absent on activities recorded before this field was introduced.

        - `init_script_size_bytes: optional number or null`

          Size of the init script (the setup script in Claude Code) in bytes; 0 when no script is set. May be absent on activities recorded before this field was introduced.

        - `num_allowed_hosts: optional number or null`

          Number of hosts on the environment's allowlist; unset when the networking mode carries no allowlist.

        - `num_environment_variables: optional number or null`

          Number of environment variables set. Variable names and values are never recorded. May be absent on activities recorded before this field was introduced.

        - `num_packages: optional number or null`

          Number of distinct package specs to install, counted across every package manager. Package specs are never recorded. May be absent on activities recorded before this field was introduced.

      - `Byoc object`

        A self-hosted environment, run on the customer's own infrastructure (type `self_hosted` in the Claude API).

        - `type: optional "byoc"`

          default: byoc

      - `Bridge object`

        An environment that represents a machine the customer runs, such as a laptop.

        - `type: optional "bridge"`

          default: bridge

    - `environment_id: string`

      Tagged ID of the created environment

    - `id: optional string`

      Unique identifier for the activity e.g. 'activity_abcd1234'

    - `created_at: optional string`

      When this activity occurred.

      format: date-time

    - `organization_id: optional string or null`

      Organization ID this activity is associated with

    - `organization_uuid: optional string or null`

      Organization UUID where the activity occurred. Null when the activity is not tied to an organization (for example, login and logout events or calls to the Compliance API).

  - `EnvironmentDeleted object`

    An environment was deleted.

    - `type: optional "environment_deleted"`

      default: environment_deleted

    - `actor: APIActor or UserActor or UnauthenticatedUserActor or 9 more`

      - `APIActor object`

        - `type: optional "api_actor"`

          default: api_actor

        - `api_key_id: string`

        - `ip_address: string`

        - `user_agent: string`

      - `UserActor object`

        - `type: optional "user_actor"`

          default: user_actor

        - `email_address: string`

          format: email

        - `ip_address: string`

        - `user_agent: string`

        - `user_id: string`

      - `UnauthenticatedUserActor object`

        - `type: optional "unauthenticated_user_actor"`

          default: unauthenticated_user_actor

        - `ip_address: string`

        - `user_agent: string`

        - `unauthenticated_email_address: optional string or null`

          format: email

      - `AnthropicActor object`

        - `type: optional "anthropic_actor"`

          default: anthropic_actor

        - `email_address: optional string or null`

          format: email

      - `SystemActor object`

        Automated background processing performed by Anthropic systems, acting
        without a user or customer credential.

        - `type: optional "system_actor"`

          default: system_actor

        - `service: optional string or null`

          Name of the automated process that performed the action, when known.

      - `AgentActor object`

        An agent acting under its own identity rather than a user's.

        - `type: optional "agent_actor"`

          default: agent_actor

        - `agent_id: string`

          The agent's ID, such as "cagt_01HX...".

      - `AdminAPIKeyActor object`

        - `type: optional "admin_api_key_actor"`

          default: admin_api_key_actor

        - `admin_api_key_id: string`

        - `ip_address: string`

        - `user_agent: string`

      - `ServiceAccountActor object`

        - `type: optional "service_account_actor"`

          default: service_account_actor

        - `ip_address: string`

        - `service_account_id: string`

        - `user_agent: string`

      - `ScimDirectorySyncActor object`

        - `type: optional "scim_directory_sync_actor"`

          default: scim_directory_sync_actor

        - `directory_id: string`

        - `workos_event_id: string`

        - `idp_connection_type: optional string or null`

      - `FederatedIdentityActor object`

        A federated external workload authenticated via a verified OIDC token.

        Carries the verified issuer, subject, and audience claims from the
        presented JWT.

        - `type: optional "federated_identity_actor"`

          default: federated_identity_actor

        - `issuer: string`

        - `subject: string`

        - `audience: optional array of string`

        - `ip_address: optional string or null`

        - `user_agent: optional string or null`

      - `FederatedActor object`

        An external identity asserted by a trusted provider — a cloud-provider
        gateway or a customer-registered federation issuer — acting without an
        Anthropic-provisioned account or service account.

        - `type: optional "federated_actor"`

          default: federated_actor

        - `provider: Aws or Azure or Gcp or Oidc`

          - `Aws object`

            Asserting party: the AWS account the organization is bound to.

            - `type: optional "aws"`

              default: aws

            - `account_id: string`

            - `signed_principal: string`

              The AWS-signed ARN of the IAM principal that requested the token.

          - `Azure object`

            Asserting party: the Azure subscription the organization is bound to.

            - `type: optional "azure"`

              default: azure

            - `subscription_id: string`

          - `Gcp object`

            Asserting party: the GCP project the organization is bound to.

            - `type: optional "gcp"`

              default: gcp

            - `project_number: string`

          - `Oidc object`

            Asserting party: a customer-registered OIDC federation issuer.

            - `type: optional "oidc"`

              default: oidc

            - `issuer: optional string or null`

              The federation issuer's URL. Null when the presented credential failed verification.

        - `ip_address: optional string or null`

        - `subject: optional string or null`

          The provider's verified identifier for the caller; its form depends on the provider.

        - `user_agent: optional string or null`

      - `AttestedDeviceActor object`

        An attested mobile device authenticated via Apple App Attest.

        - `type: optional "attested_device_actor"`

          default: attested_device_actor

        - `external_client_id: string`

        - `kid_hash: string`

        - `ip_address: optional string or null`

        - `user_agent: optional string or null`

    - `config: AnthropicCloud or Byoc or Bridge`

      Summary of the configuration the environment had when it was deleted

      - `AnthropicCloud object`

        An environment hosted by Anthropic (type `cloud` in the Claude API, a cloud environment in Claude Code): its networking mode, the size of its host allowlist, the size and SHA-256 digest of its init script, and how many environment variables and packages it sets.

        - `type: optional "anthropic_cloud"`

          default: anthropic_cloud

        - `networking_type: "custom_only" or "limited" or "package_managers_and_custom" or 2 more`

          Networking mode. Older records may say `package_managers_and_custom` or `custom_only`, earlier forms of `limited`.

          - `"custom_only"`

          - `"limited"`

          - `"package_managers_and_custom"`

          - `"unrestricted"`

          - `"unspecified"`

        - `init_script_sha256: optional string or null`

          SHA-256 digest (lowercase hex) of the init script's UTF-8 bytes; the digest of the empty string when no script is set. Lets an auditor match the event to the live script; the script itself is never recorded. May be absent on activities recorded before this field was introduced.

        - `init_script_size_bytes: optional number or null`

          Size of the init script (the setup script in Claude Code) in bytes; 0 when no script is set. May be absent on activities recorded before this field was introduced.

        - `num_allowed_hosts: optional number or null`

          Number of hosts on the environment's allowlist; unset when the networking mode carries no allowlist.

        - `num_environment_variables: optional number or null`

          Number of environment variables set. Variable names and values are never recorded. May be absent on activities recorded before this field was introduced.

        - `num_packages: optional number or null`

          Number of distinct package specs to install, counted across every package manager. Package specs are never recorded. May be absent on activities recorded before this field was introduced.

      - `Byoc object`

        A self-hosted environment, run on the customer's own infrastructure (type `self_hosted` in the Claude API).

        - `type: optional "byoc"`

          default: byoc

      - `Bridge object`

        An environment that represents a machine the customer runs, such as a laptop.

        - `type: optional "bridge"`

          default: bridge

    - `environment_id: string`

      Tagged ID of the deleted environment

    - `id: optional string`

      Unique identifier for the activity e.g. 'activity_abcd1234'

    - `created_at: optional string`

      When this activity occurred.

      format: date-time

    - `organization_id: optional string or null`

      Organization ID this activity is associated with

    - `organization_uuid: optional string or null`

      Organization UUID where the activity occurred. Null when the activity is not tied to an organization (for example, login and logout events or calls to the Compliance API).

  - `EnvironmentTokenMinted object`

    An environment access token, which the Claude Console calls an environment key, was generated.

    - `type: optional "environment_token_minted"`

      default: environment_token_minted

    - `actor: APIActor or UserActor or UnauthenticatedUserActor or 9 more`

      - `APIActor object`

        - `type: optional "api_actor"`

          default: api_actor

        - `api_key_id: string`

        - `ip_address: string`

        - `user_agent: string`

      - `UserActor object`

        - `type: optional "user_actor"`

          default: user_actor

        - `email_address: string`

          format: email

        - `ip_address: string`

        - `user_agent: string`

        - `user_id: string`

      - `UnauthenticatedUserActor object`

        - `type: optional "unauthenticated_user_actor"`

          default: unauthenticated_user_actor

        - `ip_address: string`

        - `user_agent: string`

        - `unauthenticated_email_address: optional string or null`

          format: email

      - `AnthropicActor object`

        - `type: optional "anthropic_actor"`

          default: anthropic_actor

        - `email_address: optional string or null`

          format: email

      - `SystemActor object`

        Automated background processing performed by Anthropic systems, acting
        without a user or customer credential.

        - `type: optional "system_actor"`

          default: system_actor

        - `service: optional string or null`

          Name of the automated process that performed the action, when known.

      - `AgentActor object`

        An agent acting under its own identity rather than a user's.

        - `type: optional "agent_actor"`

          default: agent_actor

        - `agent_id: string`

          The agent's ID, such as "cagt_01HX...".

      - `AdminAPIKeyActor object`

        - `type: optional "admin_api_key_actor"`

          default: admin_api_key_actor

        - `admin_api_key_id: string`

        - `ip_address: string`

        - `user_agent: string`

      - `ServiceAccountActor object`

        - `type: optional "service_account_actor"`

          default: service_account_actor

        - `ip_address: string`

        - `service_account_id: string`

        - `user_agent: string`

      - `ScimDirectorySyncActor object`

        - `type: optional "scim_directory_sync_actor"`

          default: scim_directory_sync_actor

        - `directory_id: string`

        - `workos_event_id: string`

        - `idp_connection_type: optional string or null`

      - `FederatedIdentityActor object`

        A federated external workload authenticated via a verified OIDC token.

        Carries the verified issuer, subject, and audience claims from the
        presented JWT.

        - `type: optional "federated_identity_actor"`

          default: federated_identity_actor

        - `issuer: string`

        - `subject: string`

        - `audience: optional array of string`

        - `ip_address: optional string or null`

        - `user_agent: optional string or null`

      - `FederatedActor object`

        An external identity asserted by a trusted provider — a cloud-provider
        gateway or a customer-registered federation issuer — acting without an
        Anthropic-provisioned account or service account.

        - `type: optional "federated_actor"`

          default: federated_actor

        - `provider: Aws or Azure or Gcp or Oidc`

          - `Aws object`

            Asserting party: the AWS account the organization is bound to.

            - `type: optional "aws"`

              default: aws

            - `account_id: string`

            - `signed_principal: string`

              The AWS-signed ARN of the IAM principal that requested the token.

          - `Azure object`

            Asserting party: the Azure subscription the organization is bound to.

            - `type: optional "azure"`

              default: azure

            - `subscription_id: string`

          - `Gcp object`

            Asserting party: the GCP project the organization is bound to.

            - `type: optional "gcp"`

              default: gcp

            - `project_number: string`

          - `Oidc object`

            Asserting party: a customer-registered OIDC federation issuer.

            - `type: optional "oidc"`

              default: oidc

            - `issuer: optional string or null`

              The federation issuer's URL. Null when the presented credential failed verification.

        - `ip_address: optional string or null`

        - `subject: optional string or null`

          The provider's verified identifier for the caller; its form depends on the provider.

        - `user_agent: optional string or null`

      - `AttestedDeviceActor object`

        An attested mobile device authenticated via Apple App Attest.

        - `type: optional "attested_device_actor"`

          default: attested_device_actor

        - `external_client_id: string`

        - `kid_hash: string`

        - `ip_address: optional string or null`

        - `user_agent: optional string or null`

    - `environment_id: string`

      Tagged ID of the environment the token grants access to

    - `token_id: string`

      Tagged ID of the generated token

    - `id: optional string`

      Unique identifier for the activity e.g. 'activity_abcd1234'

    - `created_at: optional string`

      When this activity occurred.

      format: date-time

    - `organization_id: optional string or null`

      Organization ID this activity is associated with

    - `organization_uuid: optional string or null`

      Organization UUID where the activity occurred. Null when the activity is not tied to an organization (for example, login and logout events or calls to the Compliance API).

    - `token_name: optional string or null`

      Name given to the token when it was generated, if any

    - `workspace_id: optional string or null`

      Tagged ID of the workspace given when the token was generated; unset when none was given, which means the organization's default workspace, if any

  - `EnvironmentTokenRevoked object`

    An environment access token, which the Claude Console calls an environment key, was revoked.

    - `type: optional "environment_token_revoked"`

      default: environment_token_revoked

    - `actor: APIActor or UserActor or UnauthenticatedUserActor or 9 more`

      - `APIActor object`

        - `type: optional "api_actor"`

          default: api_actor

        - `api_key_id: string`

        - `ip_address: string`

        - `user_agent: string`

      - `UserActor object`

        - `type: optional "user_actor"`

          default: user_actor

        - `email_address: string`

          format: email

        - `ip_address: string`

        - `user_agent: string`

        - `user_id: string`

      - `UnauthenticatedUserActor object`

        - `type: optional "unauthenticated_user_actor"`

          default: unauthenticated_user_actor

        - `ip_address: string`

        - `user_agent: string`

        - `unauthenticated_email_address: optional string or null`

          format: email

      - `AnthropicActor object`

        - `type: optional "anthropic_actor"`

          default: anthropic_actor

        - `email_address: optional string or null`

          format: email

      - `SystemActor object`

        Automated background processing performed by Anthropic systems, acting
        without a user or customer credential.

        - `type: optional "system_actor"`

          default: system_actor

        - `service: optional string or null`

          Name of the automated process that performed the action, when known.

      - `AgentActor object`

        An agent acting under its own identity rather than a user's.

        - `type: optional "agent_actor"`

          default: agent_actor

        - `agent_id: string`

          The agent's ID, such as "cagt_01HX...".

      - `AdminAPIKeyActor object`

        - `type: optional "admin_api_key_actor"`

          default: admin_api_key_actor

        - `admin_api_key_id: string`

        - `ip_address: string`

        - `user_agent: string`

      - `ServiceAccountActor object`

        - `type: optional "service_account_actor"`

          default: service_account_actor

        - `ip_address: string`

        - `service_account_id: string`

        - `user_agent: string`

      - `ScimDirectorySyncActor object`

        - `type: optional "scim_directory_sync_actor"`

          default: scim_directory_sync_actor

        - `directory_id: string`

        - `workos_event_id: string`

        - `idp_connection_type: optional string or null`

      - `FederatedIdentityActor object`

        A federated external workload authenticated via a verified OIDC token.

        Carries the verified issuer, subject, and audience claims from the
        presented JWT.

        - `type: optional "federated_identity_actor"`

          default: federated_identity_actor

        - `issuer: string`

        - `subject: string`

        - `audience: optional array of string`

        - `ip_address: optional string or null`

        - `user_agent: optional string or null`

      - `FederatedActor object`

        An external identity asserted by a trusted provider — a cloud-provider
        gateway or a customer-registered federation issuer — acting without an
        Anthropic-provisioned account or service account.

        - `type: optional "federated_actor"`

          default: federated_actor

        - `provider: Aws or Azure or Gcp or Oidc`

          - `Aws object`

            Asserting party: the AWS account the organization is bound to.

            - `type: optional "aws"`

              default: aws

            - `account_id: string`

            - `signed_principal: string`

              The AWS-signed ARN of the IAM principal that requested the token.

          - `Azure object`

            Asserting party: the Azure subscription the organization is bound to.

            - `type: optional "azure"`

              default: azure

            - `subscription_id: string`

          - `Gcp object`

            Asserting party: the GCP project the organization is bound to.

            - `type: optional "gcp"`

              default: gcp

            - `project_number: string`

          - `Oidc object`

            Asserting party: a customer-registered OIDC federation issuer.

            - `type: optional "oidc"`

              default: oidc

            - `issuer: optional string or null`

              The federation issuer's URL. Null when the presented credential failed verification.

        - `ip_address: optional string or null`

        - `subject: optional string or null`

          The provider's verified identifier for the caller; its form depends on the provider.

        - `user_agent: optional string or null`

      - `AttestedDeviceActor object`

        An attested mobile device authenticated via Apple App Attest.

        - `type: optional "attested_device_actor"`

          default: attested_device_actor

        - `external_client_id: string`

        - `kid_hash: string`

        - `ip_address: optional string or null`

        - `user_agent: optional string or null`

    - `environment_id: string`

      Tagged ID of the environment the token granted access to

    - `token_id: string`

      Tagged ID of the revoked token

    - `id: optional string`

      Unique identifier for the activity e.g. 'activity_abcd1234'

    - `created_at: optional string`

      When this activity occurred.

      format: date-time

    - `organization_id: optional string or null`

      Organization ID this activity is associated with

    - `organization_uuid: optional string or null`

      Organization UUID where the activity occurred. Null when the activity is not tied to an organization (for example, login and logout events or calls to the Compliance API).

    - `workspace_id: optional string or null`

      Tagged ID of the workspace given when the token was revoked; unset when none was given, which means the organization's default workspace, if any

  - `EnvironmentUpdated object`

    An environment was updated.

    - `type: optional "environment_updated"`

      default: environment_updated

    - `actor: APIActor or UserActor or UnauthenticatedUserActor or 9 more`

      - `APIActor object`

        - `type: optional "api_actor"`

          default: api_actor

        - `api_key_id: string`

        - `ip_address: string`

        - `user_agent: string`

      - `UserActor object`

        - `type: optional "user_actor"`

          default: user_actor

        - `email_address: string`

          format: email

        - `ip_address: string`

        - `user_agent: string`

        - `user_id: string`

      - `UnauthenticatedUserActor object`

        - `type: optional "unauthenticated_user_actor"`

          default: unauthenticated_user_actor

        - `ip_address: string`

        - `user_agent: string`

        - `unauthenticated_email_address: optional string or null`

          format: email

      - `AnthropicActor object`

        - `type: optional "anthropic_actor"`

          default: anthropic_actor

        - `email_address: optional string or null`

          format: email

      - `SystemActor object`

        Automated background processing performed by Anthropic systems, acting
        without a user or customer credential.

        - `type: optional "system_actor"`

          default: system_actor

        - `service: optional string or null`

          Name of the automated process that performed the action, when known.

      - `AgentActor object`

        An agent acting under its own identity rather than a user's.

        - `type: optional "agent_actor"`

          default: agent_actor

        - `agent_id: string`

          The agent's ID, such as "cagt_01HX...".

      - `AdminAPIKeyActor object`

        - `type: optional "admin_api_key_actor"`

          default: admin_api_key_actor

        - `admin_api_key_id: string`

        - `ip_address: string`

        - `user_agent: string`

      - `ServiceAccountActor object`

        - `type: optional "service_account_actor"`

          default: service_account_actor

        - `ip_address: string`

        - `service_account_id: string`

        - `user_agent: string`

      - `ScimDirectorySyncActor object`

        - `type: optional "scim_directory_sync_actor"`

          default: scim_directory_sync_actor

        - `directory_id: string`

        - `workos_event_id: string`

        - `idp_connection_type: optional string or null`

      - `FederatedIdentityActor object`

        A federated external workload authenticated via a verified OIDC token.

        Carries the verified issuer, subject, and audience claims from the
        presented JWT.

        - `type: optional "federated_identity_actor"`

          default: federated_identity_actor

        - `issuer: string`

        - `subject: string`

        - `audience: optional array of string`

        - `ip_address: optional string or null`

        - `user_agent: optional string or null`

      - `FederatedActor object`

        An external identity asserted by a trusted provider — a cloud-provider
        gateway or a customer-registered federation issuer — acting without an
        Anthropic-provisioned account or service account.

        - `type: optional "federated_actor"`

          default: federated_actor

        - `provider: Aws or Azure or Gcp or Oidc`

          - `Aws object`

            Asserting party: the AWS account the organization is bound to.

            - `type: optional "aws"`

              default: aws

            - `account_id: string`

            - `signed_principal: string`

              The AWS-signed ARN of the IAM principal that requested the token.

          - `Azure object`

            Asserting party: the Azure subscription the organization is bound to.

            - `type: optional "azure"`

              default: azure

            - `subscription_id: string`

          - `Gcp object`

            Asserting party: the GCP project the organization is bound to.

            - `type: optional "gcp"`

              default: gcp

            - `project_number: string`

          - `Oidc object`

            Asserting party: a customer-registered OIDC federation issuer.

            - `type: optional "oidc"`

              default: oidc

            - `issuer: optional string or null`

              The federation issuer's URL. Null when the presented credential failed verification.

        - `ip_address: optional string or null`

        - `subject: optional string or null`

          The provider's verified identifier for the caller; its form depends on the provider.

        - `user_agent: optional string or null`

      - `AttestedDeviceActor object`

        An attested mobile device authenticated via Apple App Attest.

        - `type: optional "attested_device_actor"`

          default: attested_device_actor

        - `external_client_id: string`

        - `kid_hash: string`

        - `ip_address: optional string or null`

        - `user_agent: optional string or null`

    - `environment_id: string`

      Tagged ID of the updated environment

    - `updates: array of Name or Description or Visibility or 6 more`

      The field-level changes applied in this update

      - `Name object`

        The environment's name was changed; the name itself is never recorded.

        - `type: optional "name"`

          default: name

      - `Description object`

        The environment's description was changed; the description itself is never recorded.

        - `type: optional "description"`

          default: description

      - `Visibility object`

        The environment's visibility scope was changed.

        - `type: optional "visibility"`

          default: visibility

        - `current_scope: optional "account" or "organization" or "unspecified" or null`

          Visibility scope after the change.

          - `"account"`

          - `"organization"`

          - `"unspecified"`

        - `previous_scope: optional "account" or "organization" or "unspecified" or null`

          Visibility scope before the change.

          - `"account"`

          - `"organization"`

          - `"unspecified"`

      - `Network object`

        The environment's networking settings were changed: its mode, its host allowlist, or whether package-manager or MCP server egress is allowed. On older records the mode may be `package_managers_and_custom` or `custom_only`, earlier forms of `limited`.

        - `type: optional "network"`

          default: network

        - `current_value: "custom_only" or "limited" or "package_managers_and_custom" or 2 more`

          Networking mode after the change.

          - `"custom_only"`

          - `"limited"`

          - `"package_managers_and_custom"`

          - `"unrestricted"`

          - `"unspecified"`

        - `previous_value: "custom_only" or "limited" or "package_managers_and_custom" or 2 more`

          Networking mode before the change.

          - `"custom_only"`

          - `"limited"`

          - `"package_managers_and_custom"`

          - `"unrestricted"`

          - `"unspecified"`

        - `current_allow_mcp_servers: optional boolean or null`

          Whether MCP server egress is allowed after the change; unset when the new networking mode has no such setting.

        - `current_allow_package_managers: optional boolean or null`

          Whether package-manager egress is allowed after the change; unset when the new networking mode has no such setting.

        - `current_num_allowed_hosts: optional number or null`

          Number of allowlisted hosts after the change; unset when the new networking mode carries no allowlist.

        - `num_added_hosts: optional number or null`

          Number of hosts added to the allowlist; unset when either side of the change carried no allowlist.

        - `num_removed_hosts: optional number or null`

          Number of hosts removed from the allowlist; unset when either side of the change carried no allowlist.

        - `previous_allow_mcp_servers: optional boolean or null`

          Whether MCP server egress was allowed before the change; unset when the previous networking mode has no such setting.

        - `previous_allow_package_managers: optional boolean or null`

          Whether package-manager egress was allowed before the change; unset when the previous networking mode has no such setting.

        - `previous_num_allowed_hosts: optional number or null`

          Number of allowlisted hosts before the change; unset when the previous networking mode carried no allowlist.

      - `Metadata object`

        The environment's metadata was changed; only the number of keys is recorded.

        - `type: optional "metadata"`

          default: metadata

        - `current_num_keys: number`

          Number of metadata keys after the change.

        - `previous_num_keys: number`

          Number of metadata keys before the change.

      - `InitScript object`

        The environment's init script (the setup script in Claude Code) was changed; only its size and SHA-256 digest before and after are recorded.

        - `type: optional "init_script"`

          default: init_script

        - `current_sha256: string`

          SHA-256 digest (lowercase hex) of the init script's UTF-8 bytes after the change; the digest of the empty string when no script is set.

        - `current_size_bytes: number`

          Size of the init script in bytes after the change; 0 when no script is set.

        - `previous_sha256: string`

          SHA-256 digest (lowercase hex) of the init script's UTF-8 bytes before the change; the digest of the empty string when no script was set. Lets an auditor match an event to the live script and detect a swap to a different script of the same length; the script itself is never recorded.

        - `previous_size_bytes: number`

          Size of the init script in bytes before the change; 0 when no script was set.

      - `EnvironmentVariables object`

        The environment variables were changed; only key counts are recorded, never variable names or values.

        - `type: optional "environment_variables"`

          default: environment_variables

        - `current_num_keys: number`

          Number of environment variables after the change.

        - `num_added_keys: number`

          Number of environment variables added.

        - `num_changed_keys: number`

          Number of environment variables whose value changed.

        - `num_removed_keys: number`

          Number of environment variables removed.

        - `previous_num_keys: number`

          Number of environment variables before the change.

      - `Packages object`

        The environment's packages to install were changed; only distinct-spec counts across every package manager are recorded, never the specs. A version change counts as one removed and one added.

        - `type: optional "packages"`

          default: packages

        - `current_num_packages: number`

          Number of distinct package specs to install after the change.

        - `num_added_packages: number`

          Number of package specs added under any package manager.

        - `num_removed_packages: number`

          Number of package specs removed under any package manager.

        - `previous_num_packages: number`

          Number of distinct package specs to install before the change, counted across every package manager.

      - `Products object`

        The products that may start new sessions in the environment were set, or may have been where the outcome of a failed change is not known. The earlier list is not recorded.

        - `type: optional "products"`

          default: products

        - `current_products: optional array of string`

          Names of the products that may start new sessions in the environment after the change, such as `claude_tag`; empty when every product may.

    - `id: optional string`

      Unique identifier for the activity e.g. 'activity_abcd1234'

    - `created_at: optional string`

      When this activity occurred.

      format: date-time

    - `organization_id: optional string or null`

      Organization ID this activity is associated with

    - `organization_uuid: optional string or null`

      Organization UUID where the activity occurred. Null when the activity is not tied to an organization (for example, login and logout events or calls to the Compliance API).

  - `ExtraUsageBillingEnabled object`

    Usage credit billing was enabled for an organization.

    - `type: optional "extra_usage_billing_enabled"`

      default: extra_usage_billing_enabled

    - `actor: APIActor or UserActor or UnauthenticatedUserActor or 9 more`

      - `APIActor object`

        - `type: optional "api_actor"`

          default: api_actor

        - `api_key_id: string`

        - `ip_address: string`

        - `user_agent: string`

      - `UserActor object`

        - `type: optional "user_actor"`

          default: user_actor

        - `email_address: string`

          format: email

        - `ip_address: string`

        - `user_agent: string`

        - `user_id: string`

      - `UnauthenticatedUserActor object`

        - `type: optional "unauthenticated_user_actor"`

          default: unauthenticated_user_actor

        - `ip_address: string`

        - `user_agent: string`

        - `unauthenticated_email_address: optional string or null`

          format: email

      - `AnthropicActor object`

        - `type: optional "anthropic_actor"`

          default: anthropic_actor

        - `email_address: optional string or null`

          format: email

      - `SystemActor object`

        Automated background processing performed by Anthropic systems, acting
        without a user or customer credential.

        - `type: optional "system_actor"`

          default: system_actor

        - `service: optional string or null`

          Name of the automated process that performed the action, when known.

      - `AgentActor object`

        An agent acting under its own identity rather than a user's.

        - `type: optional "agent_actor"`

          default: agent_actor

        - `agent_id: string`

          The agent's ID, such as "cagt_01HX...".

      - `AdminAPIKeyActor object`

        - `type: optional "admin_api_key_actor"`

          default: admin_api_key_actor

        - `admin_api_key_id: string`

        - `ip_address: string`

        - `user_agent: string`

      - `ServiceAccountActor object`

        - `type: optional "service_account_actor"`

          default: service_account_actor

        - `ip_address: string`

        - `service_account_id: string`

        - `user_agent: string`

      - `ScimDirectorySyncActor object`

        - `type: optional "scim_directory_sync_actor"`

          default: scim_directory_sync_actor

        - `directory_id: string`

        - `workos_event_id: string`

        - `idp_connection_type: optional string or null`

      - `FederatedIdentityActor object`

        A federated external workload authenticated via a verified OIDC token.

        Carries the verified issuer, subject, and audience claims from the
        presented JWT.

        - `type: optional "federated_identity_actor"`

          default: federated_identity_actor

        - `issuer: string`

        - `subject: string`

        - `audience: optional array of string`

        - `ip_address: optional string or null`

        - `user_agent: optional string or null`

      - `FederatedActor object`

        An external identity asserted by a trusted provider — a cloud-provider
        gateway or a customer-registered federation issuer — acting without an
        Anthropic-provisioned account or service account.

        - `type: optional "federated_actor"`

          default: federated_actor

        - `provider: Aws or Azure or Gcp or Oidc`

          - `Aws object`

            Asserting party: the AWS account the organization is bound to.

            - `type: optional "aws"`

              default: aws

            - `account_id: string`

            - `signed_principal: string`

              The AWS-signed ARN of the IAM principal that requested the token.

          - `Azure object`

            Asserting party: the Azure subscription the organization is bound to.

            - `type: optional "azure"`

              default: azure

            - `subscription_id: string`

          - `Gcp object`

            Asserting party: the GCP project the organization is bound to.

            - `type: optional "gcp"`

              default: gcp

            - `project_number: string`

          - `Oidc object`

            Asserting party: a customer-registered OIDC federation issuer.

            - `type: optional "oidc"`

              default: oidc

            - `issuer: optional string or null`

              The federation issuer's URL. Null when the presented credential failed verification.

        - `ip_address: optional string or null`

        - `subject: optional string or null`

          The provider's verified identifier for the caller; its form depends on the provider.

        - `user_agent: optional string or null`

      - `AttestedDeviceActor object`

        An attested mobile device authenticated via Apple App Attest.

        - `type: optional "attested_device_actor"`

          default: attested_device_actor

        - `external_client_id: string`

        - `kid_hash: string`

        - `ip_address: optional string or null`

        - `user_agent: optional string or null`

    - `id: optional string`

      Unique identifier for the activity e.g. 'activity_abcd1234'

    - `created_at: optional string`

      When this activity occurred.

      format: date-time

    - `organization_id: optional string or null`

      Organization ID this activity is associated with

    - `organization_uuid: optional string or null`

      Organization UUID where the activity occurred. Null when the activity is not tied to an organization (for example, login and logout events or calls to the Compliance API).

  - `ExtraUsageCreditGranted object`

    A promotional usage credit grant was claimed.

    - `type: optional "extra_usage_credit_granted"`

      default: extra_usage_credit_granted

    - `actor: APIActor or UserActor or UnauthenticatedUserActor or 9 more`

      - `APIActor object`

        - `type: optional "api_actor"`

          default: api_actor

        - `api_key_id: string`

        - `ip_address: string`

        - `user_agent: string`

      - `UserActor object`

        - `type: optional "user_actor"`

          default: user_actor

        - `email_address: string`

          format: email

        - `ip_address: string`

        - `user_agent: string`

        - `user_id: string`

      - `UnauthenticatedUserActor object`

        - `type: optional "unauthenticated_user_actor"`

          default: unauthenticated_user_actor

        - `ip_address: string`

        - `user_agent: string`

        - `unauthenticated_email_address: optional string or null`

          format: email

      - `AnthropicActor object`

        - `type: optional "anthropic_actor"`

          default: anthropic_actor

        - `email_address: optional string or null`

          format: email

      - `SystemActor object`

        Automated background processing performed by Anthropic systems, acting
        without a user or customer credential.

        - `type: optional "system_actor"`

          default: system_actor

        - `service: optional string or null`

          Name of the automated process that performed the action, when known.

      - `AgentActor object`

        An agent acting under its own identity rather than a user's.

        - `type: optional "agent_actor"`

          default: agent_actor

        - `agent_id: string`

          The agent's ID, such as "cagt_01HX...".

      - `AdminAPIKeyActor object`

        - `type: optional "admin_api_key_actor"`

          default: admin_api_key_actor

        - `admin_api_key_id: string`

        - `ip_address: string`

        - `user_agent: string`

      - `ServiceAccountActor object`

        - `type: optional "service_account_actor"`

          default: service_account_actor

        - `ip_address: string`

        - `service_account_id: string`

        - `user_agent: string`

      - `ScimDirectorySyncActor object`

        - `type: optional "scim_directory_sync_actor"`

          default: scim_directory_sync_actor

        - `directory_id: string`

        - `workos_event_id: string`

        - `idp_connection_type: optional string or null`

      - `FederatedIdentityActor object`

        A federated external workload authenticated via a verified OIDC token.

        Carries the verified issuer, subject, and audience claims from the
        presented JWT.

        - `type: optional "federated_identity_actor"`

          default: federated_identity_actor

        - `issuer: string`

        - `subject: string`

        - `audience: optional array of string`

        - `ip_address: optional string or null`

        - `user_agent: optional string or null`

      - `FederatedActor object`

        An external identity asserted by a trusted provider — a cloud-provider
        gateway or a customer-registered federation issuer — acting without an
        Anthropic-provisioned account or service account.

        - `type: optional "federated_actor"`

          default: federated_actor

        - `provider: Aws or Azure or Gcp or Oidc`

          - `Aws object`

            Asserting party: the AWS account the organization is bound to.

            - `type: optional "aws"`

              default: aws

            - `account_id: string`

            - `signed_principal: string`

              The AWS-signed ARN of the IAM principal that requested the token.

          - `Azure object`

            Asserting party: the Azure subscription the organization is bound to.

            - `type: optional "azure"`

              default: azure

            - `subscription_id: string`

          - `Gcp object`

            Asserting party: the GCP project the organization is bound to.

            - `type: optional "gcp"`

              default: gcp

            - `project_number: string`

          - `Oidc object`

            Asserting party: a customer-registered OIDC federation issuer.

            - `type: optional "oidc"`

              default: oidc

            - `issuer: optional string or null`

              The federation issuer's URL. Null when the presented credential failed verification.

        - `ip_address: optional string or null`

        - `subject: optional string or null`

          The provider's verified identifier for the caller; its form depends on the provider.

        - `user_agent: optional string or null`

      - `AttestedDeviceActor object`

        An attested mobile device authenticated via Apple App Attest.

        - `type: optional "attested_device_actor"`

          default: attested_device_actor

        - `external_client_id: string`

        - `kid_hash: string`

        - `ip_address: optional string or null`

        - `user_agent: optional string or null`

    - `id: optional string`

      Unique identifier for the activity e.g. 'activity_abcd1234'

    - `created_at: optional string`

      When this activity occurred.

      format: date-time

    - `organization_id: optional string or null`

      Organization ID this activity is associated with

    - `organization_uuid: optional string or null`

      Organization UUID where the activity occurred. Null when the activity is not tied to an organization (for example, login and logout events or calls to the Compliance API).

  - `ExtraUsageSpendLimitCreated object`

    Usage credit spend limit was created.

    - `type: optional "extra_usage_spend_limit_created"`

      default: extra_usage_spend_limit_created

    - `actor: APIActor or UserActor or UnauthenticatedUserActor or 9 more`

      - `APIActor object`

        - `type: optional "api_actor"`

          default: api_actor

        - `api_key_id: string`

        - `ip_address: string`

        - `user_agent: string`

      - `UserActor object`

        - `type: optional "user_actor"`

          default: user_actor

        - `email_address: string`

          format: email

        - `ip_address: string`

        - `user_agent: string`

        - `user_id: string`

      - `UnauthenticatedUserActor object`

        - `type: optional "unauthenticated_user_actor"`

          default: unauthenticated_user_actor

        - `ip_address: string`

        - `user_agent: string`

        - `unauthenticated_email_address: optional string or null`

          format: email

      - `AnthropicActor object`

        - `type: optional "anthropic_actor"`

          default: anthropic_actor

        - `email_address: optional string or null`

          format: email

      - `SystemActor object`

        Automated background processing performed by Anthropic systems, acting
        without a user or customer credential.

        - `type: optional "system_actor"`

          default: system_actor

        - `service: optional string or null`

          Name of the automated process that performed the action, when known.

      - `AgentActor object`

        An agent acting under its own identity rather than a user's.

        - `type: optional "agent_actor"`

          default: agent_actor

        - `agent_id: string`

          The agent's ID, such as "cagt_01HX...".

      - `AdminAPIKeyActor object`

        - `type: optional "admin_api_key_actor"`

          default: admin_api_key_actor

        - `admin_api_key_id: string`

        - `ip_address: string`

        - `user_agent: string`

      - `ServiceAccountActor object`

        - `type: optional "service_account_actor"`

          default: service_account_actor

        - `ip_address: string`

        - `service_account_id: string`

        - `user_agent: string`

      - `ScimDirectorySyncActor object`

        - `type: optional "scim_directory_sync_actor"`

          default: scim_directory_sync_actor

        - `directory_id: string`

        - `workos_event_id: string`

        - `idp_connection_type: optional string or null`

      - `FederatedIdentityActor object`

        A federated external workload authenticated via a verified OIDC token.

        Carries the verified issuer, subject, and audience claims from the
        presented JWT.

        - `type: optional "federated_identity_actor"`

          default: federated_identity_actor

        - `issuer: string`

        - `subject: string`

        - `audience: optional array of string`

        - `ip_address: optional string or null`

        - `user_agent: optional string or null`

      - `FederatedActor object`

        An external identity asserted by a trusted provider — a cloud-provider
        gateway or a customer-registered federation issuer — acting without an
        Anthropic-provisioned account or service account.

        - `type: optional "federated_actor"`

          default: federated_actor

        - `provider: Aws or Azure or Gcp or Oidc`

          - `Aws object`

            Asserting party: the AWS account the organization is bound to.

            - `type: optional "aws"`

              default: aws

            - `account_id: string`

            - `signed_principal: string`

              The AWS-signed ARN of the IAM principal that requested the token.

          - `Azure object`

            Asserting party: the Azure subscription the organization is bound to.

            - `type: optional "azure"`

              default: azure

            - `subscription_id: string`

          - `Gcp object`

            Asserting party: the GCP project the organization is bound to.

            - `type: optional "gcp"`

              default: gcp

            - `project_number: string`

          - `Oidc object`

            Asserting party: a customer-registered OIDC federation issuer.

            - `type: optional "oidc"`

              default: oidc

            - `issuer: optional string or null`

              The federation issuer's URL. Null when the presented credential failed verification.

        - `ip_address: optional string or null`

        - `subject: optional string or null`

          The provider's verified identifier for the caller; its form depends on the provider.

        - `user_agent: optional string or null`

      - `AttestedDeviceActor object`

        An attested mobile device authenticated via Apple App Attest.

        - `type: optional "attested_device_actor"`

          default: attested_device_actor

        - `external_client_id: string`

        - `kid_hash: string`

        - `ip_address: optional string or null`

        - `user_agent: optional string or null`

    - `id: optional string`

      Unique identifier for the activity e.g. 'activity_abcd1234'

    - `amount: optional number or null`

      The monthly credit limit amount in minor units (e.g. cents).

    - `created_at: optional string`

      When this activity occurred.

      format: date-time

    - `is_enabled: optional boolean or null`

      Whether the spend limit is enabled.

    - `limit_type: optional string or null`

      The type of spend limit created (e.g. organization, seat_tier, member, service, group).

    - `organization_id: optional string or null`

      Organization ID this activity is associated with

    - `organization_uuid: optional string or null`

      Organization UUID where the activity occurred. Null when the activity is not tied to an organization (for example, login and logout events or calls to the Compliance API).

    - `spend_limit_id: optional string or null`

      Tagged ID of the spend limit.

    - `user_id: optional string or null`

      **Deprecated**

      Deprecated. Tagged ID of the admin who performed the action — not the target member. Use `spend_limit_id` to look up the target member.

  - `ExtraUsageSpendLimitDeleted object`

    Usage credit spend limit was deleted.

    - `type: optional "extra_usage_spend_limit_deleted"`

      default: extra_usage_spend_limit_deleted

    - `actor: APIActor or UserActor or UnauthenticatedUserActor or 9 more`

      - `APIActor object`

        - `type: optional "api_actor"`

          default: api_actor

        - `api_key_id: string`

        - `ip_address: string`

        - `user_agent: string`

      - `UserActor object`

        - `type: optional "user_actor"`

          default: user_actor

        - `email_address: string`

          format: email

        - `ip_address: string`

        - `user_agent: string`

        - `user_id: string`

      - `UnauthenticatedUserActor object`

        - `type: optional "unauthenticated_user_actor"`

          default: unauthenticated_user_actor

        - `ip_address: string`

        - `user_agent: string`

        - `unauthenticated_email_address: optional string or null`

          format: email

      - `AnthropicActor object`

        - `type: optional "anthropic_actor"`

          default: anthropic_actor

        - `email_address: optional string or null`

          format: email

      - `SystemActor object`

        Automated background processing performed by Anthropic systems, acting
        without a user or customer credential.

        - `type: optional "system_actor"`

          default: system_actor

        - `service: optional string or null`

          Name of the automated process that performed the action, when known.

      - `AgentActor object`

        An agent acting under its own identity rather than a user's.

        - `type: optional "agent_actor"`

          default: agent_actor

        - `agent_id: string`

          The agent's ID, such as "cagt_01HX...".

      - `AdminAPIKeyActor object`

        - `type: optional "admin_api_key_actor"`

          default: admin_api_key_actor

        - `admin_api_key_id: string`

        - `ip_address: string`

        - `user_agent: string`

      - `ServiceAccountActor object`

        - `type: optional "service_account_actor"`

          default: service_account_actor

        - `ip_address: string`

        - `service_account_id: string`

        - `user_agent: string`

      - `ScimDirectorySyncActor object`

        - `type: optional "scim_directory_sync_actor"`

          default: scim_directory_sync_actor

        - `directory_id: string`

        - `workos_event_id: string`

        - `idp_connection_type: optional string or null`

      - `FederatedIdentityActor object`

        A federated external workload authenticated via a verified OIDC token.

        Carries the verified issuer, subject, and audience claims from the
        presented JWT.

        - `type: optional "federated_identity_actor"`

          default: federated_identity_actor

        - `issuer: string`

        - `subject: string`

        - `audience: optional array of string`

        - `ip_address: optional string or null`

        - `user_agent: optional string or null`

      - `FederatedActor object`

        An external identity asserted by a trusted provider — a cloud-provider
        gateway or a customer-registered federation issuer — acting without an
        Anthropic-provisioned account or service account.

        - `type: optional "federated_actor"`

          default: federated_actor

        - `provider: Aws or Azure or Gcp or Oidc`

          - `Aws object`

            Asserting party: the AWS account the organization is bound to.

            - `type: optional "aws"`

              default: aws

            - `account_id: string`

            - `signed_principal: string`

              The AWS-signed ARN of the IAM principal that requested the token.

          - `Azure object`

            Asserting party: the Azure subscription the organization is bound to.

            - `type: optional "azure"`

              default: azure

            - `subscription_id: string`

          - `Gcp object`

            Asserting party: the GCP project the organization is bound to.

            - `type: optional "gcp"`

              default: gcp

            - `project_number: string`

          - `Oidc object`

            Asserting party: a customer-registered OIDC federation issuer.

            - `type: optional "oidc"`

              default: oidc

            - `issuer: optional string or null`

              The federation issuer's URL. Null when the presented credential failed verification.

        - `ip_address: optional string or null`

        - `subject: optional string or null`

          The provider's verified identifier for the caller; its form depends on the provider.

        - `user_agent: optional string or null`

      - `AttestedDeviceActor object`

        An attested mobile device authenticated via Apple App Attest.

        - `type: optional "attested_device_actor"`

          default: attested_device_actor

        - `external_client_id: string`

        - `kid_hash: string`

        - `ip_address: optional string or null`

        - `user_agent: optional string or null`

    - `id: optional string`

      Unique identifier for the activity e.g. 'activity_abcd1234'

    - `created_at: optional string`

      When this activity occurred.

      format: date-time

    - `organization_id: optional string or null`

      Organization ID this activity is associated with

    - `organization_uuid: optional string or null`

      Organization UUID where the activity occurred. Null when the activity is not tied to an organization (for example, login and logout events or calls to the Compliance API).

    - `spend_limit_id: optional string or null`

      Tagged ID of the spend limit.

    - `user_id: optional string or null`

      **Deprecated**

      Deprecated. Tagged ID of the admin who performed the action — not the target member. Use `spend_limit_id` to look up the target member.

  - `ExtraUsageSpendLimitIncreaseRequestApproved object`

    A usage credit spend limit increase request was approved.

    - `type: optional "extra_usage_spend_limit_increase_request_approved"`

      default: extra_usage_spend_limit_increase_request_approved

    - `actor: APIActor or UserActor or UnauthenticatedUserActor or 9 more`

      - `APIActor object`

        - `type: optional "api_actor"`

          default: api_actor

        - `api_key_id: string`

        - `ip_address: string`

        - `user_agent: string`

      - `UserActor object`

        - `type: optional "user_actor"`

          default: user_actor

        - `email_address: string`

          format: email

        - `ip_address: string`

        - `user_agent: string`

        - `user_id: string`

      - `UnauthenticatedUserActor object`

        - `type: optional "unauthenticated_user_actor"`

          default: unauthenticated_user_actor

        - `ip_address: string`

        - `user_agent: string`

        - `unauthenticated_email_address: optional string or null`

          format: email

      - `AnthropicActor object`

        - `type: optional "anthropic_actor"`

          default: anthropic_actor

        - `email_address: optional string or null`

          format: email

      - `SystemActor object`

        Automated background processing performed by Anthropic systems, acting
        without a user or customer credential.

        - `type: optional "system_actor"`

          default: system_actor

        - `service: optional string or null`

          Name of the automated process that performed the action, when known.

      - `AgentActor object`

        An agent acting under its own identity rather than a user's.

        - `type: optional "agent_actor"`

          default: agent_actor

        - `agent_id: string`

          The agent's ID, such as "cagt_01HX...".

      - `AdminAPIKeyActor object`

        - `type: optional "admin_api_key_actor"`

          default: admin_api_key_actor

        - `admin_api_key_id: string`

        - `ip_address: string`

        - `user_agent: string`

      - `ServiceAccountActor object`

        - `type: optional "service_account_actor"`

          default: service_account_actor

        - `ip_address: string`

        - `service_account_id: string`

        - `user_agent: string`

      - `ScimDirectorySyncActor object`

        - `type: optional "scim_directory_sync_actor"`

          default: scim_directory_sync_actor

        - `directory_id: string`

        - `workos_event_id: string`

        - `idp_connection_type: optional string or null`

      - `FederatedIdentityActor object`

        A federated external workload authenticated via a verified OIDC token.

        Carries the verified issuer, subject, and audience claims from the
        presented JWT.

        - `type: optional "federated_identity_actor"`

          default: federated_identity_actor

        - `issuer: string`

        - `subject: string`

        - `audience: optional array of string`

        - `ip_address: optional string or null`

        - `user_agent: optional string or null`

      - `FederatedActor object`

        An external identity asserted by a trusted provider — a cloud-provider
        gateway or a customer-registered federation issuer — acting without an
        Anthropic-provisioned account or service account.

        - `type: optional "federated_actor"`

          default: federated_actor

        - `provider: Aws or Azure or Gcp or Oidc`

          - `Aws object`

            Asserting party: the AWS account the organization is bound to.

            - `type: optional "aws"`

              default: aws

            - `account_id: string`

            - `signed_principal: string`

              The AWS-signed ARN of the IAM principal that requested the token.

          - `Azure object`

            Asserting party: the Azure subscription the organization is bound to.

            - `type: optional "azure"`

              default: azure

            - `subscription_id: string`

          - `Gcp object`

            Asserting party: the GCP project the organization is bound to.

            - `type: optional "gcp"`

              default: gcp

            - `project_number: string`

          - `Oidc object`

            Asserting party: a customer-registered OIDC federation issuer.

            - `type: optional "oidc"`

              default: oidc

            - `issuer: optional string or null`

              The federation issuer's URL. Null when the presented credential failed verification.

        - `ip_address: optional string or null`

        - `subject: optional string or null`

          The provider's verified identifier for the caller; its form depends on the provider.

        - `user_agent: optional string or null`

      - `AttestedDeviceActor object`

        An attested mobile device authenticated via Apple App Attest.

        - `type: optional "attested_device_actor"`

          default: attested_device_actor

        - `external_client_id: string`

        - `kid_hash: string`

        - `ip_address: optional string or null`

        - `user_agent: optional string or null`

    - `id: optional string`

      Unique identifier for the activity e.g. 'activity_abcd1234'

    - `amount: optional number or null`

      The approved spend limit amount in minor units (e.g. cents).

    - `created_at: optional string`

      When this activity occurred.

      format: date-time

    - `organization_id: optional string or null`

      Organization ID this activity is associated with

    - `organization_uuid: optional string or null`

      Organization UUID where the activity occurred. Null when the activity is not tied to an organization (for example, login and logout events or calls to the Compliance API).

    - `requester_user_id: optional string or null`

      Tagged ID of the member who requested the increase, e.g. "user_01HX...".

    - `spend_limit_id: optional string or null`

      Tagged ID of the member's spend limit that the approval created or updated.

    - `spend_limit_increase_request_id: optional string or null`

      Tagged ID of the spend limit increase request that was approved.

  - `ExtraUsageSpendLimitIncreaseRequestDenied object`

    A usage credit spend limit increase request was denied.

    - `type: optional "extra_usage_spend_limit_increase_request_denied"`

      default: extra_usage_spend_limit_increase_request_denied

    - `actor: APIActor or UserActor or UnauthenticatedUserActor or 9 more`

      - `APIActor object`

        - `type: optional "api_actor"`

          default: api_actor

        - `api_key_id: string`

        - `ip_address: string`

        - `user_agent: string`

      - `UserActor object`

        - `type: optional "user_actor"`

          default: user_actor

        - `email_address: string`

          format: email

        - `ip_address: string`

        - `user_agent: string`

        - `user_id: string`

      - `UnauthenticatedUserActor object`

        - `type: optional "unauthenticated_user_actor"`

          default: unauthenticated_user_actor

        - `ip_address: string`

        - `user_agent: string`

        - `unauthenticated_email_address: optional string or null`

          format: email

      - `AnthropicActor object`

        - `type: optional "anthropic_actor"`

          default: anthropic_actor

        - `email_address: optional string or null`

          format: email

      - `SystemActor object`

        Automated background processing performed by Anthropic systems, acting
        without a user or customer credential.

        - `type: optional "system_actor"`

          default: system_actor

        - `service: optional string or null`

          Name of the automated process that performed the action, when known.

      - `AgentActor object`

        An agent acting under its own identity rather than a user's.

        - `type: optional "agent_actor"`

          default: agent_actor

        - `agent_id: string`

          The agent's ID, such as "cagt_01HX...".

      - `AdminAPIKeyActor object`

        - `type: optional "admin_api_key_actor"`

          default: admin_api_key_actor

        - `admin_api_key_id: string`

        - `ip_address: string`

        - `user_agent: string`

      - `ServiceAccountActor object`

        - `type: optional "service_account_actor"`

          default: service_account_actor

        - `ip_address: string`

        - `service_account_id: string`

        - `user_agent: string`

      - `ScimDirectorySyncActor object`

        - `type: optional "scim_directory_sync_actor"`

          default: scim_directory_sync_actor

        - `directory_id: string`

        - `workos_event_id: string`

        - `idp_connection_type: optional string or null`

      - `FederatedIdentityActor object`

        A federated external workload authenticated via a verified OIDC token.

        Carries the verified issuer, subject, and audience claims from the
        presented JWT.

        - `type: optional "federated_identity_actor"`

          default: federated_identity_actor

        - `issuer: string`

        - `subject: string`

        - `audience: optional array of string`

        - `ip_address: optional string or null`

        - `user_agent: optional string or null`

      - `FederatedActor object`

        An external identity asserted by a trusted provider — a cloud-provider
        gateway or a customer-registered federation issuer — acting without an
        Anthropic-provisioned account or service account.

        - `type: optional "federated_actor"`

          default: federated_actor

        - `provider: Aws or Azure or Gcp or Oidc`

          - `Aws object`

            Asserting party: the AWS account the organization is bound to.

            - `type: optional "aws"`

              default: aws

            - `account_id: string`

            - `signed_principal: string`

              The AWS-signed ARN of the IAM principal that requested the token.

          - `Azure object`

            Asserting party: the Azure subscription the organization is bound to.

            - `type: optional "azure"`

              default: azure

            - `subscription_id: string`

          - `Gcp object`

            Asserting party: the GCP project the organization is bound to.

            - `type: optional "gcp"`

              default: gcp

            - `project_number: string`

          - `Oidc object`

            Asserting party: a customer-registered OIDC federation issuer.

            - `type: optional "oidc"`

              default: oidc

            - `issuer: optional string or null`

              The federation issuer's URL. Null when the presented credential failed verification.

        - `ip_address: optional string or null`

        - `subject: optional string or null`

          The provider's verified identifier for the caller; its form depends on the provider.

        - `user_agent: optional string or null`

      - `AttestedDeviceActor object`

        An attested mobile device authenticated via Apple App Attest.

        - `type: optional "attested_device_actor"`

          default: attested_device_actor

        - `external_client_id: string`

        - `kid_hash: string`

        - `ip_address: optional string or null`

        - `user_agent: optional string or null`

    - `id: optional string`

      Unique identifier for the activity e.g. 'activity_abcd1234'

    - `created_at: optional string`

      When this activity occurred.

      format: date-time

    - `organization_id: optional string or null`

      Organization ID this activity is associated with

    - `organization_uuid: optional string or null`

      Organization UUID where the activity occurred. Null when the activity is not tied to an organization (for example, login and logout events or calls to the Compliance API).

    - `requester_user_id: optional string or null`

      Tagged ID of the member who requested the increase, e.g. "user_01HX...".

    - `spend_limit_increase_request_id: optional string or null`

      Tagged ID of the spend limit increase request that was denied.

  - `ExtraUsageSpendLimitUpdated object`

    Usage credit spend limit was updated.

    - `type: optional "extra_usage_spend_limit_updated"`

      default: extra_usage_spend_limit_updated

    - `actor: APIActor or UserActor or UnauthenticatedUserActor or 9 more`

      - `APIActor object`

        - `type: optional "api_actor"`

          default: api_actor

        - `api_key_id: string`

        - `ip_address: string`

        - `user_agent: string`

      - `UserActor object`

        - `type: optional "user_actor"`

          default: user_actor

        - `email_address: string`

          format: email

        - `ip_address: string`

        - `user_agent: string`

        - `user_id: string`

      - `UnauthenticatedUserActor object`

        - `type: optional "unauthenticated_user_actor"`

          default: unauthenticated_user_actor

        - `ip_address: string`

        - `user_agent: string`

        - `unauthenticated_email_address: optional string or null`

          format: email

      - `AnthropicActor object`

        - `type: optional "anthropic_actor"`

          default: anthropic_actor

        - `email_address: optional string or null`

          format: email

      - `SystemActor object`

        Automated background processing performed by Anthropic systems, acting
        without a user or customer credential.

        - `type: optional "system_actor"`

          default: system_actor

        - `service: optional string or null`

          Name of the automated process that performed the action, when known.

      - `AgentActor object`

        An agent acting under its own identity rather than a user's.

        - `type: optional "agent_actor"`

          default: agent_actor

        - `agent_id: string`

          The agent's ID, such as "cagt_01HX...".

      - `AdminAPIKeyActor object`

        - `type: optional "admin_api_key_actor"`

          default: admin_api_key_actor

        - `admin_api_key_id: string`

        - `ip_address: string`

        - `user_agent: string`

      - `ServiceAccountActor object`

        - `type: optional "service_account_actor"`

          default: service_account_actor

        - `ip_address: string`

        - `service_account_id: string`

        - `user_agent: string`

      - `ScimDirectorySyncActor object`

        - `type: optional "scim_directory_sync_actor"`

          default: scim_directory_sync_actor

        - `directory_id: string`

        - `workos_event_id: string`

        - `idp_connection_type: optional string or null`

      - `FederatedIdentityActor object`

        A federated external workload authenticated via a verified OIDC token.

        Carries the verified issuer, subject, and audience claims from the
        presented JWT.

        - `type: optional "federated_identity_actor"`

          default: federated_identity_actor

        - `issuer: string`

        - `subject: string`

        - `audience: optional array of string`

        - `ip_address: optional string or null`

        - `user_agent: optional string or null`

      - `FederatedActor object`

        An external identity asserted by a trusted provider — a cloud-provider
        gateway or a customer-registered federation issuer — acting without an
        Anthropic-provisioned account or service account.

        - `type: optional "federated_actor"`

          default: federated_actor

        - `provider: Aws or Azure or Gcp or Oidc`

          - `Aws object`

            Asserting party: the AWS account the organization is bound to.

            - `type: optional "aws"`

              default: aws

            - `account_id: string`

            - `signed_principal: string`

              The AWS-signed ARN of the IAM principal that requested the token.

          - `Azure object`

            Asserting party: the Azure subscription the organization is bound to.

            - `type: optional "azure"`

              default: azure

            - `subscription_id: string`

          - `Gcp object`

            Asserting party: the GCP project the organization is bound to.

            - `type: optional "gcp"`

              default: gcp

            - `project_number: string`

          - `Oidc object`

            Asserting party: a customer-registered OIDC federation issuer.

            - `type: optional "oidc"`

              default: oidc

            - `issuer: optional string or null`

              The federation issuer's URL. Null when the presented credential failed verification.

        - `ip_address: optional string or null`

        - `subject: optional string or null`

          The provider's verified identifier for the caller; its form depends on the provider.

        - `user_agent: optional string or null`

      - `AttestedDeviceActor object`

        An attested mobile device authenticated via Apple App Attest.

        - `type: optional "attested_device_actor"`

          default: attested_device_actor

        - `external_client_id: string`

        - `kid_hash: string`

        - `ip_address: optional string or null`

        - `user_agent: optional string or null`

    - `id: optional string`

      Unique identifier for the activity e.g. 'activity_abcd1234'

    - `amount: optional number or null`

      The new monthly credit limit amount in minor units (e.g. cents).

    - `created_at: optional string`

      When this activity occurred.

      format: date-time

    - `is_enabled: optional boolean or null`

      Whether the spend limit is enabled.

    - `limit_type: optional string or null`

      The type of spend limit updated (e.g. organization, seat_tier, member, service, group).

    - `organization_id: optional string or null`

      Organization ID this activity is associated with

    - `organization_uuid: optional string or null`

      Organization UUID where the activity occurred. Null when the activity is not tied to an organization (for example, login and logout events or calls to the Compliance API).

    - `spend_limit_id: optional string or null`

      Tagged ID of the spend limit.

    - `user_id: optional string or null`

      **Deprecated**

      Deprecated. Tagged ID of the admin who performed the action — not the target member. Use `spend_limit_id` to look up the target member.

  - `ClaudeFileDeleted object`

    A file was deleted.

    - `type: optional "claude_file_deleted"`

      default: claude_file_deleted

    - `actor: APIActor or UserActor or UnauthenticatedUserActor or 9 more`

      - `APIActor object`

        - `type: optional "api_actor"`

          default: api_actor

        - `api_key_id: string`

        - `ip_address: string`

        - `user_agent: string`

      - `UserActor object`

        - `type: optional "user_actor"`

          default: user_actor

        - `email_address: string`

          format: email

        - `ip_address: string`

        - `user_agent: string`

        - `user_id: string`

      - `UnauthenticatedUserActor object`

        - `type: optional "unauthenticated_user_actor"`

          default: unauthenticated_user_actor

        - `ip_address: string`

        - `user_agent: string`

        - `unauthenticated_email_address: optional string or null`

          format: email

      - `AnthropicActor object`

        - `type: optional "anthropic_actor"`

          default: anthropic_actor

        - `email_address: optional string or null`

          format: email

      - `SystemActor object`

        Automated background processing performed by Anthropic systems, acting
        without a user or customer credential.

        - `type: optional "system_actor"`

          default: system_actor

        - `service: optional string or null`

          Name of the automated process that performed the action, when known.

      - `AgentActor object`

        An agent acting under its own identity rather than a user's.

        - `type: optional "agent_actor"`

          default: agent_actor

        - `agent_id: string`

          The agent's ID, such as "cagt_01HX...".

      - `AdminAPIKeyActor object`

        - `type: optional "admin_api_key_actor"`

          default: admin_api_key_actor

        - `admin_api_key_id: string`

        - `ip_address: string`

        - `user_agent: string`

      - `ServiceAccountActor object`

        - `type: optional "service_account_actor"`

          default: service_account_actor

        - `ip_address: string`

        - `service_account_id: string`

        - `user_agent: string`

      - `ScimDirectorySyncActor object`

        - `type: optional "scim_directory_sync_actor"`

          default: scim_directory_sync_actor

        - `directory_id: string`

        - `workos_event_id: string`

        - `idp_connection_type: optional string or null`

      - `FederatedIdentityActor object`

        A federated external workload authenticated via a verified OIDC token.

        Carries the verified issuer, subject, and audience claims from the
        presented JWT.

        - `type: optional "federated_identity_actor"`

          default: federated_identity_actor

        - `issuer: string`

        - `subject: string`

        - `audience: optional array of string`

        - `ip_address: optional string or null`

        - `user_agent: optional string or null`

      - `FederatedActor object`

        An external identity asserted by a trusted provider — a cloud-provider
        gateway or a customer-registered federation issuer — acting without an
        Anthropic-provisioned account or service account.

        - `type: optional "federated_actor"`

          default: federated_actor

        - `provider: Aws or Azure or Gcp or Oidc`

          - `Aws object`

            Asserting party: the AWS account the organization is bound to.

            - `type: optional "aws"`

              default: aws

            - `account_id: string`

            - `signed_principal: string`

              The AWS-signed ARN of the IAM principal that requested the token.

          - `Azure object`

            Asserting party: the Azure subscription the organization is bound to.

            - `type: optional "azure"`

              default: azure

            - `subscription_id: string`

          - `Gcp object`

            Asserting party: the GCP project the organization is bound to.

            - `type: optional "gcp"`

              default: gcp

            - `project_number: string`

          - `Oidc object`

            Asserting party: a customer-registered OIDC federation issuer.

            - `type: optional "oidc"`

              default: oidc

            - `issuer: optional string or null`

              The federation issuer's URL. Null when the presented credential failed verification.

        - `ip_address: optional string or null`

        - `subject: optional string or null`

          The provider's verified identifier for the caller; its form depends on the provider.

        - `user_agent: optional string or null`

      - `AttestedDeviceActor object`

        An attested mobile device authenticated via Apple App Attest.

        - `type: optional "attested_device_actor"`

          default: attested_device_actor

        - `external_client_id: string`

        - `kid_hash: string`

        - `ip_address: optional string or null`

        - `user_agent: optional string or null`

    - `claude_file_id: string`

      Tagged ID of the file that was deleted, e.g. "claude_file_01HX...".

    - `id: optional string`

      Unique identifier for the activity e.g. 'activity_abcd1234'

    - `created_at: optional string`

      When this activity occurred.

      format: date-time

    - `organization_id: optional string or null`

      Organization ID this activity is associated with

    - `organization_uuid: optional string or null`

      Organization UUID where the activity occurred. Null when the activity is not tied to an organization (for example, login and logout events or calls to the Compliance API).

    - `filename: optional string or null`

      **Deprecated**

      No longer populated. The name can't be looked up once the file is deleted.

  - `ClaudeFileUploaded object`

    A file was uploaded.

    - `type: optional "claude_file_uploaded"`

      default: claude_file_uploaded

    - `actor: APIActor or UserActor or UnauthenticatedUserActor or 9 more`

      - `APIActor object`

        - `type: optional "api_actor"`

          default: api_actor

        - `api_key_id: string`

        - `ip_address: string`

        - `user_agent: string`

      - `UserActor object`

        - `type: optional "user_actor"`

          default: user_actor

        - `email_address: string`

          format: email

        - `ip_address: string`

        - `user_agent: string`

        - `user_id: string`

      - `UnauthenticatedUserActor object`

        - `type: optional "unauthenticated_user_actor"`

          default: unauthenticated_user_actor

        - `ip_address: string`

        - `user_agent: string`

        - `unauthenticated_email_address: optional string or null`

          format: email

      - `AnthropicActor object`

        - `type: optional "anthropic_actor"`

          default: anthropic_actor

        - `email_address: optional string or null`

          format: email

      - `SystemActor object`

        Automated background processing performed by Anthropic systems, acting
        without a user or customer credential.

        - `type: optional "system_actor"`

          default: system_actor

        - `service: optional string or null`

          Name of the automated process that performed the action, when known.

      - `AgentActor object`

        An agent acting under its own identity rather than a user's.

        - `type: optional "agent_actor"`

          default: agent_actor

        - `agent_id: string`

          The agent's ID, such as "cagt_01HX...".

      - `AdminAPIKeyActor object`

        - `type: optional "admin_api_key_actor"`

          default: admin_api_key_actor

        - `admin_api_key_id: string`

        - `ip_address: string`

        - `user_agent: string`

      - `ServiceAccountActor object`

        - `type: optional "service_account_actor"`

          default: service_account_actor

        - `ip_address: string`

        - `service_account_id: string`

        - `user_agent: string`

      - `ScimDirectorySyncActor object`

        - `type: optional "scim_directory_sync_actor"`

          default: scim_directory_sync_actor

        - `directory_id: string`

        - `workos_event_id: string`

        - `idp_connection_type: optional string or null`

      - `FederatedIdentityActor object`

        A federated external workload authenticated via a verified OIDC token.

        Carries the verified issuer, subject, and audience claims from the
        presented JWT.

        - `type: optional "federated_identity_actor"`

          default: federated_identity_actor

        - `issuer: string`

        - `subject: string`

        - `audience: optional array of string`

        - `ip_address: optional string or null`

        - `user_agent: optional string or null`

      - `FederatedActor object`

        An external identity asserted by a trusted provider — a cloud-provider
        gateway or a customer-registered federation issuer — acting without an
        Anthropic-provisioned account or service account.

        - `type: optional "federated_actor"`

          default: federated_actor

        - `provider: Aws or Azure or Gcp or Oidc`

          - `Aws object`

            Asserting party: the AWS account the organization is bound to.

            - `type: optional "aws"`

              default: aws

            - `account_id: string`

            - `signed_principal: string`

              The AWS-signed ARN of the IAM principal that requested the token.

          - `Azure object`

            Asserting party: the Azure subscription the organization is bound to.

            - `type: optional "azure"`

              default: azure

            - `subscription_id: string`

          - `Gcp object`

            Asserting party: the GCP project the organization is bound to.

            - `type: optional "gcp"`

              default: gcp

            - `project_number: string`

          - `Oidc object`

            Asserting party: a customer-registered OIDC federation issuer.

            - `type: optional "oidc"`

              default: oidc

            - `issuer: optional string or null`

              The federation issuer's URL. Null when the presented credential failed verification.

        - `ip_address: optional string or null`

        - `subject: optional string or null`

          The provider's verified identifier for the caller; its form depends on the provider.

        - `user_agent: optional string or null`

      - `AttestedDeviceActor object`

        An attested mobile device authenticated via Apple App Attest.

        - `type: optional "attested_device_actor"`

          default: attested_device_actor

        - `external_client_id: string`

        - `kid_hash: string`

        - `ip_address: optional string or null`

        - `user_agent: optional string or null`

    - `claude_file_id: string`

      Tagged ID of the file that was uploaded, e.g. "claude_file_01HX...".

    - `id: optional string`

      Unique identifier for the activity e.g. 'activity_abcd1234'

    - `claude_chat_id: optional string or null`

      Chat ID if known at upload time (null for the upload-then-attach flow). To find which chats a file was later attached to, use `GET /v1/compliance/apps/chats/files/{claude_file_id}`.

    - `claude_project_id: optional string or null`

      Project ID if file was uploaded to a project

    - `created_at: optional string`

      When this activity occurred.

      format: date-time

    - `inference_hooks_not_checked_reason: optional "circuit_breaker_tripped" or "failed_open" or "unspecified" or null`

      Why this file was stored with no verdict from the Inference hooks endpoint. Absent when the file was checked. Absence does not prove that a check ran. The field is also absent in shadow mode, when the Inference hooks rollout percentage left the file out, where no check applies to this upload, and on records from before this field existed.

      - `"circuit_breaker_tripped"`

      - `"failed_open"`

      - `"unspecified"`

    - `organization_id: optional string or null`

      Organization ID this activity is associated with

    - `organization_uuid: optional string or null`

      Organization UUID where the activity occurred. Null when the activity is not tied to an organization (for example, login and logout events or calls to the Compliance API).

    - `purview_sensitivity_labels: optional Found or NotApplicable or Unreadable or NotChecked or null`

      The Microsoft Purview sensitivity labels that the file had when it was uploaded. Null or absent when no answer was recorded, for example because Anthropic had not enabled this field for the organization when the file was uploaded. An absent value does not show that the field was off. Only `found` with an empty `labels` means that the file had no label. `found` alone does not mean that the file had one, so a rule that looks for labeled files must test the entries of `labels` and not only `type`. Treat a `type` that you do not recognize as an answer that is not known. The values come from unsigned text inside the file, so they are a signal to alert on and not proof of how the file is classified. They are not encrypted with the organization's customer-managed key, if it has one.

      - `Found object`

        The file's labels were read. If `labels` is empty, every place where a file of this type can store a label was read, and the file has no label other than ones marked disabled or removed.

        - `type: optional "found"`

          default: found

        - `labels: optional array of object`

          The labels that the file applies, in no particular order: at most 16, and no two with the same `label_id` and `entra_tenant_id`. If there is at least one, others may exist, because part of the file could not be read, the file names more than 16, or an ID in it is not a GUID.

          - `label_id: string`

            ID of the label in Microsoft Purview, a lowercase GUID.

          - `entra_tenant_id: optional string or null`

            Directory (tenant) ID of the Microsoft Entra tenant that the label belongs to, a lowercase GUID. Null or absent when the file does not name exactly one tenant for the label, or names something that is not a GUID.

          - `has_protection: optional boolean or null`

            Whether the file says that the label encrypts it. Null or absent when the file does not say.

          - `label_name: optional string or null`

            The name that the file gives the label, at most 256 characters. Returned only in file metadata and on the files of chat messages, not in the Activity Feed. It can differ from the label's display name in Microsoft Purview, so use `label_id` to look that up. Null or absent when no name was recorded, for example because the file stores no usable name or was uploaded before Anthropic began recording names.

          - `set_at: optional string or null`

            When the file says the label was applied, in UTC and whole seconds. Null or absent when it gives no time that can be read.

            format: date-time

      - `NotApplicable object`

        Labels are not read from files of this type, whether or not such a file could hold one.

        - `type: optional "not_applicable"`

          default: not_applicable

      - `Unreadable object`

        No label could be read because of the file itself, for example because it is damaged or in an older Office format such as .doc.

        - `type: optional "unreadable"`

          default: unreadable

      - `NotChecked object`

        The read was not made or not completed for a reason that has nothing to do with the file's content, such as a timeout.

        - `type: optional "not_checked"`

          default: not_checked

    - `filename: optional string or null`

      **Deprecated**

      No longer populated: the feed carries the object id; resolve the name via the Compliance API.

  - `GheConfigurationCreated object`

    Admin created a GHE configuration.

    - `type: optional "ghe_configuration_created"`

      default: ghe_configuration_created

    - `actor: APIActor or UserActor or UnauthenticatedUserActor or 9 more`

      - `APIActor object`

        - `type: optional "api_actor"`

          default: api_actor

        - `api_key_id: string`

        - `ip_address: string`

        - `user_agent: string`

      - `UserActor object`

        - `type: optional "user_actor"`

          default: user_actor

        - `email_address: string`

          format: email

        - `ip_address: string`

        - `user_agent: string`

        - `user_id: string`

      - `UnauthenticatedUserActor object`

        - `type: optional "unauthenticated_user_actor"`

          default: unauthenticated_user_actor

        - `ip_address: string`

        - `user_agent: string`

        - `unauthenticated_email_address: optional string or null`

          format: email

      - `AnthropicActor object`

        - `type: optional "anthropic_actor"`

          default: anthropic_actor

        - `email_address: optional string or null`

          format: email

      - `SystemActor object`

        Automated background processing performed by Anthropic systems, acting
        without a user or customer credential.

        - `type: optional "system_actor"`

          default: system_actor

        - `service: optional string or null`

          Name of the automated process that performed the action, when known.

      - `AgentActor object`

        An agent acting under its own identity rather than a user's.

        - `type: optional "agent_actor"`

          default: agent_actor

        - `agent_id: string`

          The agent's ID, such as "cagt_01HX...".

      - `AdminAPIKeyActor object`

        - `type: optional "admin_api_key_actor"`

          default: admin_api_key_actor

        - `admin_api_key_id: string`

        - `ip_address: string`

        - `user_agent: string`

      - `ServiceAccountActor object`

        - `type: optional "service_account_actor"`

          default: service_account_actor

        - `ip_address: string`

        - `service_account_id: string`

        - `user_agent: string`

      - `ScimDirectorySyncActor object`

        - `type: optional "scim_directory_sync_actor"`

          default: scim_directory_sync_actor

        - `directory_id: string`

        - `workos_event_id: string`

        - `idp_connection_type: optional string or null`

      - `FederatedIdentityActor object`

        A federated external workload authenticated via a verified OIDC token.

        Carries the verified issuer, subject, and audience claims from the
        presented JWT.

        - `type: optional "federated_identity_actor"`

          default: federated_identity_actor

        - `issuer: string`

        - `subject: string`

        - `audience: optional array of string`

        - `ip_address: optional string or null`

        - `user_agent: optional string or null`

      - `FederatedActor object`

        An external identity asserted by a trusted provider — a cloud-provider
        gateway or a customer-registered federation issuer — acting without an
        Anthropic-provisioned account or service account.

        - `type: optional "federated_actor"`

          default: federated_actor

        - `provider: Aws or Azure or Gcp or Oidc`

          - `Aws object`

            Asserting party: the AWS account the organization is bound to.

            - `type: optional "aws"`

              default: aws

            - `account_id: string`

            - `signed_principal: string`

              The AWS-signed ARN of the IAM principal that requested the token.

          - `Azure object`

            Asserting party: the Azure subscription the organization is bound to.

            - `type: optional "azure"`

              default: azure

            - `subscription_id: string`

          - `Gcp object`

            Asserting party: the GCP project the organization is bound to.

            - `type: optional "gcp"`

              default: gcp

            - `project_number: string`

          - `Oidc object`

            Asserting party: a customer-registered OIDC federation issuer.

            - `type: optional "oidc"`

              default: oidc

            - `issuer: optional string or null`

              The federation issuer's URL. Null when the presented credential failed verification.

        - `ip_address: optional string or null`

        - `subject: optional string or null`

          The provider's verified identifier for the caller; its form depends on the provider.

        - `user_agent: optional string or null`

      - `AttestedDeviceActor object`

        An attested mobile device authenticated via Apple App Attest.

        - `type: optional "attested_device_actor"`

          default: attested_device_actor

        - `external_client_id: string`

        - `kid_hash: string`

        - `ip_address: optional string or null`

        - `user_agent: optional string or null`

    - `ghe_configuration_id: string`

      ID of the GHE configuration

    - `id: optional string`

      Unique identifier for the activity e.g. 'activity_abcd1234'

    - `created_at: optional string`

      When this activity occurred.

      format: date-time

    - `display_name: optional string or null`

      Display name given to the configuration

    - `hostname: optional string or null`

      Hostname of the GitHub Enterprise instance

    - `organization_id: optional string or null`

      Organization ID this activity is associated with

    - `organization_uuid: optional string or null`

      Organization UUID where the activity occurred. Null when the activity is not tied to an organization (for example, login and logout events or calls to the Compliance API).

    - `port: optional number or null`

      Custom port, if not the HTTPS default

  - `GheConfigurationDeleted object`

    Admin deleted a GHE configuration.

    - `type: optional "ghe_configuration_deleted"`

      default: ghe_configuration_deleted

    - `actor: APIActor or UserActor or UnauthenticatedUserActor or 9 more`

      - `APIActor object`

        - `type: optional "api_actor"`

          default: api_actor

        - `api_key_id: string`

        - `ip_address: string`

        - `user_agent: string`

      - `UserActor object`

        - `type: optional "user_actor"`

          default: user_actor

        - `email_address: string`

          format: email

        - `ip_address: string`

        - `user_agent: string`

        - `user_id: string`

      - `UnauthenticatedUserActor object`

        - `type: optional "unauthenticated_user_actor"`

          default: unauthenticated_user_actor

        - `ip_address: string`

        - `user_agent: string`

        - `unauthenticated_email_address: optional string or null`

          format: email

      - `AnthropicActor object`

        - `type: optional "anthropic_actor"`

          default: anthropic_actor

        - `email_address: optional string or null`

          format: email

      - `SystemActor object`

        Automated background processing performed by Anthropic systems, acting
        without a user or customer credential.

        - `type: optional "system_actor"`

          default: system_actor

        - `service: optional string or null`

          Name of the automated process that performed the action, when known.

      - `AgentActor object`

        An agent acting under its own identity rather than a user's.

        - `type: optional "agent_actor"`

          default: agent_actor

        - `agent_id: string`

          The agent's ID, such as "cagt_01HX...".

      - `AdminAPIKeyActor object`

        - `type: optional "admin_api_key_actor"`

          default: admin_api_key_actor

        - `admin_api_key_id: string`

        - `ip_address: string`

        - `user_agent: string`

      - `ServiceAccountActor object`

        - `type: optional "service_account_actor"`

          default: service_account_actor

        - `ip_address: string`

        - `service_account_id: string`

        - `user_agent: string`

      - `ScimDirectorySyncActor object`

        - `type: optional "scim_directory_sync_actor"`

          default: scim_directory_sync_actor

        - `directory_id: string`

        - `workos_event_id: string`

        - `idp_connection_type: optional string or null`

      - `FederatedIdentityActor object`

        A federated external workload authenticated via a verified OIDC token.

        Carries the verified issuer, subject, and audience claims from the
        presented JWT.

        - `type: optional "federated_identity_actor"`

          default: federated_identity_actor

        - `issuer: string`

        - `subject: string`

        - `audience: optional array of string`

        - `ip_address: optional string or null`

        - `user_agent: optional string or null`

      - `FederatedActor object`

        An external identity asserted by a trusted provider — a cloud-provider
        gateway or a customer-registered federation issuer — acting without an
        Anthropic-provisioned account or service account.

        - `type: optional "federated_actor"`

          default: federated_actor

        - `provider: Aws or Azure or Gcp or Oidc`

          - `Aws object`

            Asserting party: the AWS account the organization is bound to.

            - `type: optional "aws"`

              default: aws

            - `account_id: string`

            - `signed_principal: string`

              The AWS-signed ARN of the IAM principal that requested the token.

          - `Azure object`

            Asserting party: the Azure subscription the organization is bound to.

            - `type: optional "azure"`

              default: azure

            - `subscription_id: string`

          - `Gcp object`

            Asserting party: the GCP project the organization is bound to.

            - `type: optional "gcp"`

              default: gcp

            - `project_number: string`

          - `Oidc object`

            Asserting party: a customer-registered OIDC federation issuer.

            - `type: optional "oidc"`

              default: oidc

            - `issuer: optional string or null`

              The federation issuer's URL. Null when the presented credential failed verification.

        - `ip_address: optional string or null`

        - `subject: optional string or null`

          The provider's verified identifier for the caller; its form depends on the provider.

        - `user_agent: optional string or null`

      - `AttestedDeviceActor object`

        An attested mobile device authenticated via Apple App Attest.

        - `type: optional "attested_device_actor"`

          default: attested_device_actor

        - `external_client_id: string`

        - `kid_hash: string`

        - `ip_address: optional string or null`

        - `user_agent: optional string or null`

    - `ghe_configuration_id: string`

      ID of the GHE configuration

    - `id: optional string`

      Unique identifier for the activity e.g. 'activity_abcd1234'

    - `created_at: optional string`

      When this activity occurred.

      format: date-time

    - `display_name: optional string or null`

      Display name the configuration had when deleted

    - `hostname: optional string or null`

      Hostname of the GitHub Enterprise instance

    - `organization_id: optional string or null`

      Organization ID this activity is associated with

    - `organization_uuid: optional string or null`

      Organization UUID where the activity occurred. Null when the activity is not tied to an organization (for example, login and logout events or calls to the Compliance API).

    - `port: optional number or null`

      Custom port, if not the HTTPS default

  - `GheConfigurationUpdated object`

    Admin updated a GHE configuration. Previous/new field pairs are recorded only for settings that changed in the update; secret credentials are never recorded, only whether they were replaced.

    - `type: optional "ghe_configuration_updated"`

      default: ghe_configuration_updated

    - `actor: APIActor or UserActor or UnauthenticatedUserActor or 9 more`

      - `APIActor object`

        - `type: optional "api_actor"`

          default: api_actor

        - `api_key_id: string`

        - `ip_address: string`

        - `user_agent: string`

      - `UserActor object`

        - `type: optional "user_actor"`

          default: user_actor

        - `email_address: string`

          format: email

        - `ip_address: string`

        - `user_agent: string`

        - `user_id: string`

      - `UnauthenticatedUserActor object`

        - `type: optional "unauthenticated_user_actor"`

          default: unauthenticated_user_actor

        - `ip_address: string`

        - `user_agent: string`

        - `unauthenticated_email_address: optional string or null`

          format: email

      - `AnthropicActor object`

        - `type: optional "anthropic_actor"`

          default: anthropic_actor

        - `email_address: optional string or null`

          format: email

      - `SystemActor object`

        Automated background processing performed by Anthropic systems, acting
        without a user or customer credential.

        - `type: optional "system_actor"`

          default: system_actor

        - `service: optional string or null`

          Name of the automated process that performed the action, when known.

      - `AgentActor object`

        An agent acting under its own identity rather than a user's.

        - `type: optional "agent_actor"`

          default: agent_actor

        - `agent_id: string`

          The agent's ID, such as "cagt_01HX...".

      - `AdminAPIKeyActor object`

        - `type: optional "admin_api_key_actor"`

          default: admin_api_key_actor

        - `admin_api_key_id: string`

        - `ip_address: string`

        - `user_agent: string`

      - `ServiceAccountActor object`

        - `type: optional "service_account_actor"`

          default: service_account_actor

        - `ip_address: string`

        - `service_account_id: string`

        - `user_agent: string`

      - `ScimDirectorySyncActor object`

        - `type: optional "scim_directory_sync_actor"`

          default: scim_directory_sync_actor

        - `directory_id: string`

        - `workos_event_id: string`

        - `idp_connection_type: optional string or null`

      - `FederatedIdentityActor object`

        A federated external workload authenticated via a verified OIDC token.

        Carries the verified issuer, subject, and audience claims from the
        presented JWT.

        - `type: optional "federated_identity_actor"`

          default: federated_identity_actor

        - `issuer: string`

        - `subject: string`

        - `audience: optional array of string`

        - `ip_address: optional string or null`

        - `user_agent: optional string or null`

      - `FederatedActor object`

        An external identity asserted by a trusted provider — a cloud-provider
        gateway or a customer-registered federation issuer — acting without an
        Anthropic-provisioned account or service account.

        - `type: optional "federated_actor"`

          default: federated_actor

        - `provider: Aws or Azure or Gcp or Oidc`

          - `Aws object`

            Asserting party: the AWS account the organization is bound to.

            - `type: optional "aws"`

              default: aws

            - `account_id: string`

            - `signed_principal: string`

              The AWS-signed ARN of the IAM principal that requested the token.

          - `Azure object`

            Asserting party: the Azure subscription the organization is bound to.

            - `type: optional "azure"`

              default: azure

            - `subscription_id: string`

          - `Gcp object`

            Asserting party: the GCP project the organization is bound to.

            - `type: optional "gcp"`

              default: gcp

            - `project_number: string`

          - `Oidc object`

            Asserting party: a customer-registered OIDC federation issuer.

            - `type: optional "oidc"`

              default: oidc

            - `issuer: optional string or null`

              The federation issuer's URL. Null when the presented credential failed verification.

        - `ip_address: optional string or null`

        - `subject: optional string or null`

          The provider's verified identifier for the caller; its form depends on the provider.

        - `user_agent: optional string or null`

      - `AttestedDeviceActor object`

        An attested mobile device authenticated via Apple App Attest.

        - `type: optional "attested_device_actor"`

          default: attested_device_actor

        - `external_client_id: string`

        - `kid_hash: string`

        - `ip_address: optional string or null`

        - `user_agent: optional string or null`

    - `ghe_configuration_id: string`

      ID of the GHE configuration

    - `id: optional string`

      Unique identifier for the activity e.g. 'activity_abcd1234'

    - `created_at: optional string`

      When this activity occurred.

      format: date-time

    - `custom_ca_certificate_updated: optional boolean or null`

      Whether the custom CA certificate was replaced in this update

    - `display_name: optional string or null`

      New display name, when it changed

    - `github_app_client_id: optional string or null`

      New GitHub App client ID, when it changed

    - `github_app_client_secret_updated: optional boolean or null`

      Whether the GitHub App client secret was replaced in this update

    - `github_app_id: optional number or null`

      New GitHub App ID, when it changed

    - `github_app_private_key_updated: optional boolean or null`

      Whether the GitHub App private key was replaced in this update

    - `hostname: optional string or null`

      Hostname of the GitHub Enterprise instance (immutable; included for context)

    - `is_active: optional boolean or null`

      New active state, when it changed

    - `organization_id: optional string or null`

      Organization ID this activity is associated with

    - `organization_uuid: optional string or null`

      Organization UUID where the activity occurred. Null when the activity is not tied to an organization (for example, login and logout events or calls to the Compliance API).

    - `port: optional number or null`

      New port, when it changed

    - `previous_display_name: optional string or null`

      Display name before the change, when it changed

    - `previous_github_app_client_id: optional string or null`

      GitHub App client ID before the change, when it changed

    - `previous_github_app_id: optional number or null`

      GitHub App ID before the change, when it changed

    - `previous_is_active: optional boolean or null`

      Active state before the change, when it changed

    - `previous_port: optional number or null`

      Port before the change, when it changed

    - `read_replica_hostnames_updated: optional boolean or null`

      Whether the read replica hostnames were replaced in this update

    - `webhook_secret_updated: optional boolean or null`

      Whether the webhook secret was replaced in this update

  - `GheUserConnected object`

    User connected to a GHE instance.

    - `type: optional "ghe_user_connected"`

      default: ghe_user_connected

    - `actor: APIActor or UserActor or UnauthenticatedUserActor or 9 more`

      - `APIActor object`

        - `type: optional "api_actor"`

          default: api_actor

        - `api_key_id: string`

        - `ip_address: string`

        - `user_agent: string`

      - `UserActor object`

        - `type: optional "user_actor"`

          default: user_actor

        - `email_address: string`

          format: email

        - `ip_address: string`

        - `user_agent: string`

        - `user_id: string`

      - `UnauthenticatedUserActor object`

        - `type: optional "unauthenticated_user_actor"`

          default: unauthenticated_user_actor

        - `ip_address: string`

        - `user_agent: string`

        - `unauthenticated_email_address: optional string or null`

          format: email

      - `AnthropicActor object`

        - `type: optional "anthropic_actor"`

          default: anthropic_actor

        - `email_address: optional string or null`

          format: email

      - `SystemActor object`

        Automated background processing performed by Anthropic systems, acting
        without a user or customer credential.

        - `type: optional "system_actor"`

          default: system_actor

        - `service: optional string or null`

          Name of the automated process that performed the action, when known.

      - `AgentActor object`

        An agent acting under its own identity rather than a user's.

        - `type: optional "agent_actor"`

          default: agent_actor

        - `agent_id: string`

          The agent's ID, such as "cagt_01HX...".

      - `AdminAPIKeyActor object`

        - `type: optional "admin_api_key_actor"`

          default: admin_api_key_actor

        - `admin_api_key_id: string`

        - `ip_address: string`

        - `user_agent: string`

      - `ServiceAccountActor object`

        - `type: optional "service_account_actor"`

          default: service_account_actor

        - `ip_address: string`

        - `service_account_id: string`

        - `user_agent: string`

      - `ScimDirectorySyncActor object`

        - `type: optional "scim_directory_sync_actor"`

          default: scim_directory_sync_actor

        - `directory_id: string`

        - `workos_event_id: string`

        - `idp_connection_type: optional string or null`

      - `FederatedIdentityActor object`

        A federated external workload authenticated via a verified OIDC token.

        Carries the verified issuer, subject, and audience claims from the
        presented JWT.

        - `type: optional "federated_identity_actor"`

          default: federated_identity_actor

        - `issuer: string`

        - `subject: string`

        - `audience: optional array of string`

        - `ip_address: optional string or null`

        - `user_agent: optional string or null`

      - `FederatedActor object`

        An external identity asserted by a trusted provider — a cloud-provider
        gateway or a customer-registered federation issuer — acting without an
        Anthropic-provisioned account or service account.

        - `type: optional "federated_actor"`

          default: federated_actor

        - `provider: Aws or Azure or Gcp or Oidc`

          - `Aws object`

            Asserting party: the AWS account the organization is bound to.

            - `type: optional "aws"`

              default: aws

            - `account_id: string`

            - `signed_principal: string`

              The AWS-signed ARN of the IAM principal that requested the token.

          - `Azure object`

            Asserting party: the Azure subscription the organization is bound to.

            - `type: optional "azure"`

              default: azure

            - `subscription_id: string`

          - `Gcp object`

            Asserting party: the GCP project the organization is bound to.

            - `type: optional "gcp"`

              default: gcp

            - `project_number: string`

          - `Oidc object`

            Asserting party: a customer-registered OIDC federation issuer.

            - `type: optional "oidc"`

              default: oidc

            - `issuer: optional string or null`

              The federation issuer's URL. Null when the presented credential failed verification.

        - `ip_address: optional string or null`

        - `subject: optional string or null`

          The provider's verified identifier for the caller; its form depends on the provider.

        - `user_agent: optional string or null`

      - `AttestedDeviceActor object`

        An attested mobile device authenticated via Apple App Attest.

        - `type: optional "attested_device_actor"`

          default: attested_device_actor

        - `external_client_id: string`

        - `kid_hash: string`

        - `ip_address: optional string or null`

        - `user_agent: optional string or null`

    - `id: optional string`

      Unique identifier for the activity e.g. 'activity_abcd1234'

    - `created_at: optional string`

      When this activity occurred.

      format: date-time

    - `ghe_configuration_id: optional string or null`

      ID of the GHE configuration

    - `organization_id: optional string or null`

      Organization ID this activity is associated with

    - `organization_uuid: optional string or null`

      Organization UUID where the activity occurred. Null when the activity is not tied to an organization (for example, login and logout events or calls to the Compliance API).

  - `GheUserDisconnected object`

    User disconnected from a GHE instance.

    - `type: optional "ghe_user_disconnected"`

      default: ghe_user_disconnected

    - `actor: APIActor or UserActor or UnauthenticatedUserActor or 9 more`

      - `APIActor object`

        - `type: optional "api_actor"`

          default: api_actor

        - `api_key_id: string`

        - `ip_address: string`

        - `user_agent: string`

      - `UserActor object`

        - `type: optional "user_actor"`

          default: user_actor

        - `email_address: string`

          format: email

        - `ip_address: string`

        - `user_agent: string`

        - `user_id: string`

      - `UnauthenticatedUserActor object`

        - `type: optional "unauthenticated_user_actor"`

          default: unauthenticated_user_actor

        - `ip_address: string`

        - `user_agent: string`

        - `unauthenticated_email_address: optional string or null`

          format: email

      - `AnthropicActor object`

        - `type: optional "anthropic_actor"`

          default: anthropic_actor

        - `email_address: optional string or null`

          format: email

      - `SystemActor object`

        Automated background processing performed by Anthropic systems, acting
        without a user or customer credential.

        - `type: optional "system_actor"`

          default: system_actor

        - `service: optional string or null`

          Name of the automated process that performed the action, when known.

      - `AgentActor object`

        An agent acting under its own identity rather than a user's.

        - `type: optional "agent_actor"`

          default: agent_actor

        - `agent_id: string`

          The agent's ID, such as "cagt_01HX...".

      - `AdminAPIKeyActor object`

        - `type: optional "admin_api_key_actor"`

          default: admin_api_key_actor

        - `admin_api_key_id: string`

        - `ip_address: string`

        - `user_agent: string`

      - `ServiceAccountActor object`

        - `type: optional "service_account_actor"`

          default: service_account_actor

        - `ip_address: string`

        - `service_account_id: string`

        - `user_agent: string`

      - `ScimDirectorySyncActor object`

        - `type: optional "scim_directory_sync_actor"`

          default: scim_directory_sync_actor

        - `directory_id: string`

        - `workos_event_id: string`

        - `idp_connection_type: optional string or null`

      - `FederatedIdentityActor object`

        A federated external workload authenticated via a verified OIDC token.

        Carries the verified issuer, subject, and audience claims from the
        presented JWT.

        - `type: optional "federated_identity_actor"`

          default: federated_identity_actor

        - `issuer: string`

        - `subject: string`

        - `audience: optional array of string`

        - `ip_address: optional string or null`

        - `user_agent: optional string or null`

      - `FederatedActor object`

        An external identity asserted by a trusted provider — a cloud-provider
        gateway or a customer-registered federation issuer — acting without an
        Anthropic-provisioned account or service account.

        - `type: optional "federated_actor"`

          default: federated_actor

        - `provider: Aws or Azure or Gcp or Oidc`

          - `Aws object`

            Asserting party: the AWS account the organization is bound to.

            - `type: optional "aws"`

              default: aws

            - `account_id: string`

            - `signed_principal: string`

              The AWS-signed ARN of the IAM principal that requested the token.

          - `Azure object`

            Asserting party: the Azure subscription the organization is bound to.

            - `type: optional "azure"`

              default: azure

            - `subscription_id: string`

          - `Gcp object`

            Asserting party: the GCP project the organization is bound to.

            - `type: optional "gcp"`

              default: gcp

            - `project_number: string`

          - `Oidc object`

            Asserting party: a customer-registered OIDC federation issuer.

            - `type: optional "oidc"`

              default: oidc

            - `issuer: optional string or null`

              The federation issuer's URL. Null when the presented credential failed verification.

        - `ip_address: optional string or null`

        - `subject: optional string or null`

          The provider's verified identifier for the caller; its form depends on the provider.

        - `user_agent: optional string or null`

      - `AttestedDeviceActor object`

        An attested mobile device authenticated via Apple App Attest.

        - `type: optional "attested_device_actor"`

          default: attested_device_actor

        - `external_client_id: string`

        - `kid_hash: string`

        - `ip_address: optional string or null`

        - `user_agent: optional string or null`

    - `id: optional string`

      Unique identifier for the activity e.g. 'activity_abcd1234'

    - `created_at: optional string`

      When this activity occurred.

      format: date-time

    - `ghe_configuration_id: optional string or null`

      ID of the GHE configuration

    - `organization_id: optional string or null`

      Organization ID this activity is associated with

    - `organization_uuid: optional string or null`

      Organization UUID where the activity occurred. Null when the activity is not tied to an organization (for example, login and logout events or calls to the Compliance API).

  - `GheWebhookSignatureInvalid object`

    Webhook signature validation failed.

    - `type: optional "ghe_webhook_signature_invalid"`

      default: ghe_webhook_signature_invalid

    - `actor: APIActor or UserActor or UnauthenticatedUserActor or 9 more`

      - `APIActor object`

        - `type: optional "api_actor"`

          default: api_actor

        - `api_key_id: string`

        - `ip_address: string`

        - `user_agent: string`

      - `UserActor object`

        - `type: optional "user_actor"`

          default: user_actor

        - `email_address: string`

          format: email

        - `ip_address: string`

        - `user_agent: string`

        - `user_id: string`

      - `UnauthenticatedUserActor object`

        - `type: optional "unauthenticated_user_actor"`

          default: unauthenticated_user_actor

        - `ip_address: string`

        - `user_agent: string`

        - `unauthenticated_email_address: optional string or null`

          format: email

      - `AnthropicActor object`

        - `type: optional "anthropic_actor"`

          default: anthropic_actor

        - `email_address: optional string or null`

          format: email

      - `SystemActor object`

        Automated background processing performed by Anthropic systems, acting
        without a user or customer credential.

        - `type: optional "system_actor"`

          default: system_actor

        - `service: optional string or null`

          Name of the automated process that performed the action, when known.

      - `AgentActor object`

        An agent acting under its own identity rather than a user's.

        - `type: optional "agent_actor"`

          default: agent_actor

        - `agent_id: string`

          The agent's ID, such as "cagt_01HX...".

      - `AdminAPIKeyActor object`

        - `type: optional "admin_api_key_actor"`

          default: admin_api_key_actor

        - `admin_api_key_id: string`

        - `ip_address: string`

        - `user_agent: string`

      - `ServiceAccountActor object`

        - `type: optional "service_account_actor"`

          default: service_account_actor

        - `ip_address: string`

        - `service_account_id: string`

        - `user_agent: string`

      - `ScimDirectorySyncActor object`

        - `type: optional "scim_directory_sync_actor"`

          default: scim_directory_sync_actor

        - `directory_id: string`

        - `workos_event_id: string`

        - `idp_connection_type: optional string or null`

      - `FederatedIdentityActor object`

        A federated external workload authenticated via a verified OIDC token.

        Carries the verified issuer, subject, and audience claims from the
        presented JWT.

        - `type: optional "federated_identity_actor"`

          default: federated_identity_actor

        - `issuer: string`

        - `subject: string`

        - `audience: optional array of string`

        - `ip_address: optional string or null`

        - `user_agent: optional string or null`

      - `FederatedActor object`

        An external identity asserted by a trusted provider — a cloud-provider
        gateway or a customer-registered federation issuer — acting without an
        Anthropic-provisioned account or service account.

        - `type: optional "federated_actor"`

          default: federated_actor

        - `provider: Aws or Azure or Gcp or Oidc`

          - `Aws object`

            Asserting party: the AWS account the organization is bound to.

            - `type: optional "aws"`

              default: aws

            - `account_id: string`

            - `signed_principal: string`

              The AWS-signed ARN of the IAM principal that requested the token.

          - `Azure object`

            Asserting party: the Azure subscription the organization is bound to.

            - `type: optional "azure"`

              default: azure

            - `subscription_id: string`

          - `Gcp object`

            Asserting party: the GCP project the organization is bound to.

            - `type: optional "gcp"`

              default: gcp

            - `project_number: string`

          - `Oidc object`

            Asserting party: a customer-registered OIDC federation issuer.

            - `type: optional "oidc"`

              default: oidc

            - `issuer: optional string or null`

              The federation issuer's URL. Null when the presented credential failed verification.

        - `ip_address: optional string or null`

        - `subject: optional string or null`

          The provider's verified identifier for the caller; its form depends on the provider.

        - `user_agent: optional string or null`

      - `AttestedDeviceActor object`

        An attested mobile device authenticated via Apple App Attest.

        - `type: optional "attested_device_actor"`

          default: attested_device_actor

        - `external_client_id: string`

        - `kid_hash: string`

        - `ip_address: optional string or null`

        - `user_agent: optional string or null`

    - `ghe_configuration_id: string`

      ID of the GHE configuration

    - `id: optional string`

      Unique identifier for the activity e.g. 'activity_abcd1234'

    - `created_at: optional string`

      When this activity occurred.

      format: date-time

    - `organization_id: optional string or null`

      Organization ID this activity is associated with

    - `organization_uuid: optional string or null`

      Organization UUID where the activity occurred. Null when the activity is not tied to an organization (for example, login and logout events or calls to the Compliance API).

  - `ClaudeGitHubIntegrationCreated object`

    A GitHub integration was enabled for the organization.

    - `type: optional "claude_github_integration_created"`

      default: claude_github_integration_created

    - `actor: APIActor or UserActor or UnauthenticatedUserActor or 9 more`

      - `APIActor object`

        - `type: optional "api_actor"`

          default: api_actor

        - `api_key_id: string`

        - `ip_address: string`

        - `user_agent: string`

      - `UserActor object`

        - `type: optional "user_actor"`

          default: user_actor

        - `email_address: string`

          format: email

        - `ip_address: string`

        - `user_agent: string`

        - `user_id: string`

      - `UnauthenticatedUserActor object`

        - `type: optional "unauthenticated_user_actor"`

          default: unauthenticated_user_actor

        - `ip_address: string`

        - `user_agent: string`

        - `unauthenticated_email_address: optional string or null`

          format: email

      - `AnthropicActor object`

        - `type: optional "anthropic_actor"`

          default: anthropic_actor

        - `email_address: optional string or null`

          format: email

      - `SystemActor object`

        Automated background processing performed by Anthropic systems, acting
        without a user or customer credential.

        - `type: optional "system_actor"`

          default: system_actor

        - `service: optional string or null`

          Name of the automated process that performed the action, when known.

      - `AgentActor object`

        An agent acting under its own identity rather than a user's.

        - `type: optional "agent_actor"`

          default: agent_actor

        - `agent_id: string`

          The agent's ID, such as "cagt_01HX...".

      - `AdminAPIKeyActor object`

        - `type: optional "admin_api_key_actor"`

          default: admin_api_key_actor

        - `admin_api_key_id: string`

        - `ip_address: string`

        - `user_agent: string`

      - `ServiceAccountActor object`

        - `type: optional "service_account_actor"`

          default: service_account_actor

        - `ip_address: string`

        - `service_account_id: string`

        - `user_agent: string`

      - `ScimDirectorySyncActor object`

        - `type: optional "scim_directory_sync_actor"`

          default: scim_directory_sync_actor

        - `directory_id: string`

        - `workos_event_id: string`

        - `idp_connection_type: optional string or null`

      - `FederatedIdentityActor object`

        A federated external workload authenticated via a verified OIDC token.

        Carries the verified issuer, subject, and audience claims from the
        presented JWT.

        - `type: optional "federated_identity_actor"`

          default: federated_identity_actor

        - `issuer: string`

        - `subject: string`

        - `audience: optional array of string`

        - `ip_address: optional string or null`

        - `user_agent: optional string or null`

      - `FederatedActor object`

        An external identity asserted by a trusted provider — a cloud-provider
        gateway or a customer-registered federation issuer — acting without an
        Anthropic-provisioned account or service account.

        - `type: optional "federated_actor"`

          default: federated_actor

        - `provider: Aws or Azure or Gcp or Oidc`

          - `Aws object`

            Asserting party: the AWS account the organization is bound to.

            - `type: optional "aws"`

              default: aws

            - `account_id: string`

            - `signed_principal: string`

              The AWS-signed ARN of the IAM principal that requested the token.

          - `Azure object`

            Asserting party: the Azure subscription the organization is bound to.

            - `type: optional "azure"`

              default: azure

            - `subscription_id: string`

          - `Gcp object`

            Asserting party: the GCP project the organization is bound to.

            - `type: optional "gcp"`

              default: gcp

            - `project_number: string`

          - `Oidc object`

            Asserting party: a customer-registered OIDC federation issuer.

            - `type: optional "oidc"`

              default: oidc

            - `issuer: optional string or null`

              The federation issuer's URL. Null when the presented credential failed verification.

        - `ip_address: optional string or null`

        - `subject: optional string or null`

          The provider's verified identifier for the caller; its form depends on the provider.

        - `user_agent: optional string or null`

      - `AttestedDeviceActor object`

        An attested mobile device authenticated via Apple App Attest.

        - `type: optional "attested_device_actor"`

          default: attested_device_actor

        - `external_client_id: string`

        - `kid_hash: string`

        - `ip_address: optional string or null`

        - `user_agent: optional string or null`

    - `integration_id: string`

      Tagged ID of the GitHub integration, e.g. "claude_sync_source_01HX...".

    - `id: optional string`

      Unique identifier for the activity e.g. 'activity_abcd1234'

    - `attestations: optional array of object`

      Legal attestations given with this change, such as "safe_for_phi"; empty when the request carried none.

      - `type: string`

        Attestation type, such as "safe_for_phi" (acceptance of the HIPAA notice shown for the change).

      - `content_hash: string`

        Digest of the legal text that was accepted, identifying its version, as the actor's client reported it (not verified against a known document).

    - `created_at: optional string`

      When this activity occurred.

      format: date-time

    - `enabled: optional boolean or null`

      Whether the integration is enabled after this change.

    - `organization_id: optional string or null`

      Organization ID this activity is associated with

    - `organization_name: optional string or null`

      Name of the GitHub organization the integration is connected to, when known.

    - `organization_uuid: optional string or null`

      Organization UUID where the activity occurred. Null when the activity is not tied to an organization (for example, login and logout events or calls to the Compliance API).

    - `previous_enabled: optional boolean or null`

      Whether the integration was enabled before this change; null when the integration had never been configured.

    - `repository_name: optional string or null`

      Name of the GitHub repository the integration is connected to, when known.

  - `ClaudeGitHubIntegrationDeleted object`

    A GitHub integration was disabled for the organization.

    - `type: optional "claude_github_integration_deleted"`

      default: claude_github_integration_deleted

    - `actor: APIActor or UserActor or UnauthenticatedUserActor or 9 more`

      - `APIActor object`

        - `type: optional "api_actor"`

          default: api_actor

        - `api_key_id: string`

        - `ip_address: string`

        - `user_agent: string`

      - `UserActor object`

        - `type: optional "user_actor"`

          default: user_actor

        - `email_address: string`

          format: email

        - `ip_address: string`

        - `user_agent: string`

        - `user_id: string`

      - `UnauthenticatedUserActor object`

        - `type: optional "unauthenticated_user_actor"`

          default: unauthenticated_user_actor

        - `ip_address: string`

        - `user_agent: string`

        - `unauthenticated_email_address: optional string or null`

          format: email

      - `AnthropicActor object`

        - `type: optional "anthropic_actor"`

          default: anthropic_actor

        - `email_address: optional string or null`

          format: email

      - `SystemActor object`

        Automated background processing performed by Anthropic systems, acting
        without a user or customer credential.

        - `type: optional "system_actor"`

          default: system_actor

        - `service: optional string or null`

          Name of the automated process that performed the action, when known.

      - `AgentActor object`

        An agent acting under its own identity rather than a user's.

        - `type: optional "agent_actor"`

          default: agent_actor

        - `agent_id: string`

          The agent's ID, such as "cagt_01HX...".

      - `AdminAPIKeyActor object`

        - `type: optional "admin_api_key_actor"`

          default: admin_api_key_actor

        - `admin_api_key_id: string`

        - `ip_address: string`

        - `user_agent: string`

      - `ServiceAccountActor object`

        - `type: optional "service_account_actor"`

          default: service_account_actor

        - `ip_address: string`

        - `service_account_id: string`

        - `user_agent: string`

      - `ScimDirectorySyncActor object`

        - `type: optional "scim_directory_sync_actor"`

          default: scim_directory_sync_actor

        - `directory_id: string`

        - `workos_event_id: string`

        - `idp_connection_type: optional string or null`

      - `FederatedIdentityActor object`

        A federated external workload authenticated via a verified OIDC token.

        Carries the verified issuer, subject, and audience claims from the
        presented JWT.

        - `type: optional "federated_identity_actor"`

          default: federated_identity_actor

        - `issuer: string`

        - `subject: string`

        - `audience: optional array of string`

        - `ip_address: optional string or null`

        - `user_agent: optional string or null`

      - `FederatedActor object`

        An external identity asserted by a trusted provider — a cloud-provider
        gateway or a customer-registered federation issuer — acting without an
        Anthropic-provisioned account or service account.

        - `type: optional "federated_actor"`

          default: federated_actor

        - `provider: Aws or Azure or Gcp or Oidc`

          - `Aws object`

            Asserting party: the AWS account the organization is bound to.

            - `type: optional "aws"`

              default: aws

            - `account_id: string`

            - `signed_principal: string`

              The AWS-signed ARN of the IAM principal that requested the token.

          - `Azure object`

            Asserting party: the Azure subscription the organization is bound to.

            - `type: optional "azure"`

              default: azure

            - `subscription_id: string`

          - `Gcp object`

            Asserting party: the GCP project the organization is bound to.

            - `type: optional "gcp"`

              default: gcp

            - `project_number: string`

          - `Oidc object`

            Asserting party: a customer-registered OIDC federation issuer.

            - `type: optional "oidc"`

              default: oidc

            - `issuer: optional string or null`

              The federation issuer's URL. Null when the presented credential failed verification.

        - `ip_address: optional string or null`

        - `subject: optional string or null`

          The provider's verified identifier for the caller; its form depends on the provider.

        - `user_agent: optional string or null`

      - `AttestedDeviceActor object`

        An attested mobile device authenticated via Apple App Attest.

        - `type: optional "attested_device_actor"`

          default: attested_device_actor

        - `external_client_id: string`

        - `kid_hash: string`

        - `ip_address: optional string or null`

        - `user_agent: optional string or null`

    - `integration_id: string`

      Tagged ID of the GitHub integration, e.g. "claude_sync_source_01HX...".

    - `id: optional string`

      Unique identifier for the activity e.g. 'activity_abcd1234'

    - `created_at: optional string`

      When this activity occurred.

      format: date-time

    - `enabled: optional boolean or null`

      Whether the integration is enabled after this change.

    - `organization_id: optional string or null`

      Organization ID this activity is associated with

    - `organization_name: optional string or null`

      Name of the GitHub organization the integration was connected to, when known.

    - `organization_uuid: optional string or null`

      Organization UUID where the activity occurred. Null when the activity is not tied to an organization (for example, login and logout events or calls to the Compliance API).

    - `previous_enabled: optional boolean or null`

      Whether the integration was enabled before this change; null when the integration had never been configured.

    - `repository_name: optional string or null`

      Name of the GitHub repository the integration was connected to, when known.

  - `ClaudeGitHubIntegrationUpdated object`

    A GitHub integration's configuration was updated.

    - `type: optional "claude_github_integration_updated"`

      default: claude_github_integration_updated

    - `actor: APIActor or UserActor or UnauthenticatedUserActor or 9 more`

      - `APIActor object`

        - `type: optional "api_actor"`

          default: api_actor

        - `api_key_id: string`

        - `ip_address: string`

        - `user_agent: string`

      - `UserActor object`

        - `type: optional "user_actor"`

          default: user_actor

        - `email_address: string`

          format: email

        - `ip_address: string`

        - `user_agent: string`

        - `user_id: string`

      - `UnauthenticatedUserActor object`

        - `type: optional "unauthenticated_user_actor"`

          default: unauthenticated_user_actor

        - `ip_address: string`

        - `user_agent: string`

        - `unauthenticated_email_address: optional string or null`

          format: email

      - `AnthropicActor object`

        - `type: optional "anthropic_actor"`

          default: anthropic_actor

        - `email_address: optional string or null`

          format: email

      - `SystemActor object`

        Automated background processing performed by Anthropic systems, acting
        without a user or customer credential.

        - `type: optional "system_actor"`

          default: system_actor

        - `service: optional string or null`

          Name of the automated process that performed the action, when known.

      - `AgentActor object`

        An agent acting under its own identity rather than a user's.

        - `type: optional "agent_actor"`

          default: agent_actor

        - `agent_id: string`

          The agent's ID, such as "cagt_01HX...".

      - `AdminAPIKeyActor object`

        - `type: optional "admin_api_key_actor"`

          default: admin_api_key_actor

        - `admin_api_key_id: string`

        - `ip_address: string`

        - `user_agent: string`

      - `ServiceAccountActor object`

        - `type: optional "service_account_actor"`

          default: service_account_actor

        - `ip_address: string`

        - `service_account_id: string`

        - `user_agent: string`

      - `ScimDirectorySyncActor object`

        - `type: optional "scim_directory_sync_actor"`

          default: scim_directory_sync_actor

        - `directory_id: string`

        - `workos_event_id: string`

        - `idp_connection_type: optional string or null`

      - `FederatedIdentityActor object`

        A federated external workload authenticated via a verified OIDC token.

        Carries the verified issuer, subject, and audience claims from the
        presented JWT.

        - `type: optional "federated_identity_actor"`

          default: federated_identity_actor

        - `issuer: string`

        - `subject: string`

        - `audience: optional array of string`

        - `ip_address: optional string or null`

        - `user_agent: optional string or null`

      - `FederatedActor object`

        An external identity asserted by a trusted provider — a cloud-provider
        gateway or a customer-registered federation issuer — acting without an
        Anthropic-provisioned account or service account.

        - `type: optional "federated_actor"`

          default: federated_actor

        - `provider: Aws or Azure or Gcp or Oidc`

          - `Aws object`

            Asserting party: the AWS account the organization is bound to.

            - `type: optional "aws"`

              default: aws

            - `account_id: string`

            - `signed_principal: string`

              The AWS-signed ARN of the IAM principal that requested the token.

          - `Azure object`

            Asserting party: the Azure subscription the organization is bound to.

            - `type: optional "azure"`

              default: azure

            - `subscription_id: string`

          - `Gcp object`

            Asserting party: the GCP project the organization is bound to.

            - `type: optional "gcp"`

              default: gcp

            - `project_number: string`

          - `Oidc object`

            Asserting party: a customer-registered OIDC federation issuer.

            - `type: optional "oidc"`

              default: oidc

            - `issuer: optional string or null`

              The federation issuer's URL. Null when the presented credential failed verification.

        - `ip_address: optional string or null`

        - `subject: optional string or null`

          The provider's verified identifier for the caller; its form depends on the provider.

        - `user_agent: optional string or null`

      - `AttestedDeviceActor object`

        An attested mobile device authenticated via Apple App Attest.

        - `type: optional "attested_device_actor"`

          default: attested_device_actor

        - `external_client_id: string`

        - `kid_hash: string`

        - `ip_address: optional string or null`

        - `user_agent: optional string or null`

    - `integration_id: string`

      Tagged ID of the GitHub integration, e.g. "claude_sync_source_01HX...".

    - `id: optional string`

      Unique identifier for the activity e.g. 'activity_abcd1234'

    - `created_at: optional string`

      When this activity occurred.

      format: date-time

    - `organization_id: optional string or null`

      Organization ID this activity is associated with

    - `organization_name: optional string or null`

      Name of the GitHub organization the integration is connected to, when known.

    - `organization_uuid: optional string or null`

      Organization UUID where the activity occurred. Null when the activity is not tied to an organization (for example, login and logout events or calls to the Compliance API).

    - `repository_name: optional string or null`

      Name of the GitHub repository the integration is connected to, when known.

  - `GitHubAppInstallationLinked object`

    An installation of the Claude GitHub App or the Claude Approvals GitHub App (a GitHub organization or user account where the App is installed) was linked to the organization, letting the organization's Claude Code features act on that GitHub account's repositories through it.

    - `type: optional "github_app_installation_linked"`

      default: github_app_installation_linked

    - `actor: APIActor or UserActor or UnauthenticatedUserActor or 9 more`

      - `APIActor object`

        - `type: optional "api_actor"`

          default: api_actor

        - `api_key_id: string`

        - `ip_address: string`

        - `user_agent: string`

      - `UserActor object`

        - `type: optional "user_actor"`

          default: user_actor

        - `email_address: string`

          format: email

        - `ip_address: string`

        - `user_agent: string`

        - `user_id: string`

      - `UnauthenticatedUserActor object`

        - `type: optional "unauthenticated_user_actor"`

          default: unauthenticated_user_actor

        - `ip_address: string`

        - `user_agent: string`

        - `unauthenticated_email_address: optional string or null`

          format: email

      - `AnthropicActor object`

        - `type: optional "anthropic_actor"`

          default: anthropic_actor

        - `email_address: optional string or null`

          format: email

      - `SystemActor object`

        Automated background processing performed by Anthropic systems, acting
        without a user or customer credential.

        - `type: optional "system_actor"`

          default: system_actor

        - `service: optional string or null`

          Name of the automated process that performed the action, when known.

      - `AgentActor object`

        An agent acting under its own identity rather than a user's.

        - `type: optional "agent_actor"`

          default: agent_actor

        - `agent_id: string`

          The agent's ID, such as "cagt_01HX...".

      - `AdminAPIKeyActor object`

        - `type: optional "admin_api_key_actor"`

          default: admin_api_key_actor

        - `admin_api_key_id: string`

        - `ip_address: string`

        - `user_agent: string`

      - `ServiceAccountActor object`

        - `type: optional "service_account_actor"`

          default: service_account_actor

        - `ip_address: string`

        - `service_account_id: string`

        - `user_agent: string`

      - `ScimDirectorySyncActor object`

        - `type: optional "scim_directory_sync_actor"`

          default: scim_directory_sync_actor

        - `directory_id: string`

        - `workos_event_id: string`

        - `idp_connection_type: optional string or null`

      - `FederatedIdentityActor object`

        A federated external workload authenticated via a verified OIDC token.

        Carries the verified issuer, subject, and audience claims from the
        presented JWT.

        - `type: optional "federated_identity_actor"`

          default: federated_identity_actor

        - `issuer: string`

        - `subject: string`

        - `audience: optional array of string`

        - `ip_address: optional string or null`

        - `user_agent: optional string or null`

      - `FederatedActor object`

        An external identity asserted by a trusted provider — a cloud-provider
        gateway or a customer-registered federation issuer — acting without an
        Anthropic-provisioned account or service account.

        - `type: optional "federated_actor"`

          default: federated_actor

        - `provider: Aws or Azure or Gcp or Oidc`

          - `Aws object`

            Asserting party: the AWS account the organization is bound to.

            - `type: optional "aws"`

              default: aws

            - `account_id: string`

            - `signed_principal: string`

              The AWS-signed ARN of the IAM principal that requested the token.

          - `Azure object`

            Asserting party: the Azure subscription the organization is bound to.

            - `type: optional "azure"`

              default: azure

            - `subscription_id: string`

          - `Gcp object`

            Asserting party: the GCP project the organization is bound to.

            - `type: optional "gcp"`

              default: gcp

            - `project_number: string`

          - `Oidc object`

            Asserting party: a customer-registered OIDC federation issuer.

            - `type: optional "oidc"`

              default: oidc

            - `issuer: optional string or null`

              The federation issuer's URL. Null when the presented credential failed verification.

        - `ip_address: optional string or null`

        - `subject: optional string or null`

          The provider's verified identifier for the caller; its form depends on the provider.

        - `user_agent: optional string or null`

      - `AttestedDeviceActor object`

        An attested mobile device authenticated via Apple App Attest.

        - `type: optional "attested_device_actor"`

          default: attested_device_actor

        - `external_client_id: string`

        - `kid_hash: string`

        - `ip_address: optional string or null`

        - `user_agent: optional string or null`

    - `github_installation_id: number`

      Numeric GitHub ID of the installation that was linked

    - `id: optional string`

      Unique identifier for the activity e.g. 'activity_abcd1234'

    - `created_at: optional string`

      When this activity occurred.

      format: date-time

    - `github_account_login: optional string or null`

      Login of the GitHub organization or user account the App is installed on

    - `github_account_type: optional string or null`

      Whether that GitHub account is an organization or a user account, as reported by GitHub ("Organization" or "User")

    - `github_app: optional "claude_approvals" or "unspecified" or null`

      Which GitHub App the installation belongs to. Set only for the Claude Approvals GitHub App (`claude_approvals`); when absent, the installation belongs to the Claude GitHub App.

      - `"claude_approvals"`

      - `"unspecified"`

    - `organization_id: optional string or null`

      Organization ID this activity is associated with

    - `organization_uuid: optional string or null`

      Organization UUID where the activity occurred. Null when the activity is not tied to an organization (for example, login and logout events or calls to the Compliance API).

  - `GitHubAppInstallationUnlinked object`

    An installation of the Claude GitHub App or the Claude Approvals GitHub App was unlinked from the organization, so the organization's Claude Code features can no longer act on that GitHub account's repositories through it.

    - `type: optional "github_app_installation_unlinked"`

      default: github_app_installation_unlinked

    - `actor: APIActor or UserActor or UnauthenticatedUserActor or 9 more`

      - `APIActor object`

        - `type: optional "api_actor"`

          default: api_actor

        - `api_key_id: string`

        - `ip_address: string`

        - `user_agent: string`

      - `UserActor object`

        - `type: optional "user_actor"`

          default: user_actor

        - `email_address: string`

          format: email

        - `ip_address: string`

        - `user_agent: string`

        - `user_id: string`

      - `UnauthenticatedUserActor object`

        - `type: optional "unauthenticated_user_actor"`

          default: unauthenticated_user_actor

        - `ip_address: string`

        - `user_agent: string`

        - `unauthenticated_email_address: optional string or null`

          format: email

      - `AnthropicActor object`

        - `type: optional "anthropic_actor"`

          default: anthropic_actor

        - `email_address: optional string or null`

          format: email

      - `SystemActor object`

        Automated background processing performed by Anthropic systems, acting
        without a user or customer credential.

        - `type: optional "system_actor"`

          default: system_actor

        - `service: optional string or null`

          Name of the automated process that performed the action, when known.

      - `AgentActor object`

        An agent acting under its own identity rather than a user's.

        - `type: optional "agent_actor"`

          default: agent_actor

        - `agent_id: string`

          The agent's ID, such as "cagt_01HX...".

      - `AdminAPIKeyActor object`

        - `type: optional "admin_api_key_actor"`

          default: admin_api_key_actor

        - `admin_api_key_id: string`

        - `ip_address: string`

        - `user_agent: string`

      - `ServiceAccountActor object`

        - `type: optional "service_account_actor"`

          default: service_account_actor

        - `ip_address: string`

        - `service_account_id: string`

        - `user_agent: string`

      - `ScimDirectorySyncActor object`

        - `type: optional "scim_directory_sync_actor"`

          default: scim_directory_sync_actor

        - `directory_id: string`

        - `workos_event_id: string`

        - `idp_connection_type: optional string or null`

      - `FederatedIdentityActor object`

        A federated external workload authenticated via a verified OIDC token.

        Carries the verified issuer, subject, and audience claims from the
        presented JWT.

        - `type: optional "federated_identity_actor"`

          default: federated_identity_actor

        - `issuer: string`

        - `subject: string`

        - `audience: optional array of string`

        - `ip_address: optional string or null`

        - `user_agent: optional string or null`

      - `FederatedActor object`

        An external identity asserted by a trusted provider — a cloud-provider
        gateway or a customer-registered federation issuer — acting without an
        Anthropic-provisioned account or service account.

        - `type: optional "federated_actor"`

          default: federated_actor

        - `provider: Aws or Azure or Gcp or Oidc`

          - `Aws object`

            Asserting party: the AWS account the organization is bound to.

            - `type: optional "aws"`

              default: aws

            - `account_id: string`

            - `signed_principal: string`

              The AWS-signed ARN of the IAM principal that requested the token.

          - `Azure object`

            Asserting party: the Azure subscription the organization is bound to.

            - `type: optional "azure"`

              default: azure

            - `subscription_id: string`

          - `Gcp object`

            Asserting party: the GCP project the organization is bound to.

            - `type: optional "gcp"`

              default: gcp

            - `project_number: string`

          - `Oidc object`

            Asserting party: a customer-registered OIDC federation issuer.

            - `type: optional "oidc"`

              default: oidc

            - `issuer: optional string or null`

              The federation issuer's URL. Null when the presented credential failed verification.

        - `ip_address: optional string or null`

        - `subject: optional string or null`

          The provider's verified identifier for the caller; its form depends on the provider.

        - `user_agent: optional string or null`

      - `AttestedDeviceActor object`

        An attested mobile device authenticated via Apple App Attest.

        - `type: optional "attested_device_actor"`

          default: attested_device_actor

        - `external_client_id: string`

        - `kid_hash: string`

        - `ip_address: optional string or null`

        - `user_agent: optional string or null`

    - `github_installation_id: number`

      Numeric GitHub ID of the installation that was unlinked

    - `id: optional string`

      Unique identifier for the activity e.g. 'activity_abcd1234'

    - `created_at: optional string`

      When this activity occurred.

      format: date-time

    - `github_account_login: optional string or null`

      Login of the GitHub organization or user account the App is installed on

    - `github_account_type: optional string or null`

      Whether that GitHub account is an organization or a user account, as reported by GitHub ("Organization" or "User")

    - `github_app: optional "claude_approvals" or "unspecified" or null`

      Which GitHub App the installation belongs to. Set only for the Claude Approvals GitHub App (`claude_approvals`); when absent, the installation belongs to the Claude GitHub App.

      - `"claude_approvals"`

      - `"unspecified"`

    - `organization_id: optional string or null`

      Organization ID this activity is associated with

    - `organization_uuid: optional string or null`

      Organization UUID where the activity occurred. Null when the activity is not tied to an organization (for example, login and logout events or calls to the Compliance API).

  - `GitHubAppLinkAllowlistUpdated object`

    The organization's allowlist of GitHub accounts for the Claude GitHub App was turned on or off, or the accounts on it were changed.

    - `type: optional "github_app_link_allowlist_updated"`

      default: github_app_link_allowlist_updated

    - `actor: APIActor or UserActor or UnauthenticatedUserActor or 9 more`

      - `APIActor object`

        - `type: optional "api_actor"`

          default: api_actor

        - `api_key_id: string`

        - `ip_address: string`

        - `user_agent: string`

      - `UserActor object`

        - `type: optional "user_actor"`

          default: user_actor

        - `email_address: string`

          format: email

        - `ip_address: string`

        - `user_agent: string`

        - `user_id: string`

      - `UnauthenticatedUserActor object`

        - `type: optional "unauthenticated_user_actor"`

          default: unauthenticated_user_actor

        - `ip_address: string`

        - `user_agent: string`

        - `unauthenticated_email_address: optional string or null`

          format: email

      - `AnthropicActor object`

        - `type: optional "anthropic_actor"`

          default: anthropic_actor

        - `email_address: optional string or null`

          format: email

      - `SystemActor object`

        Automated background processing performed by Anthropic systems, acting
        without a user or customer credential.

        - `type: optional "system_actor"`

          default: system_actor

        - `service: optional string or null`

          Name of the automated process that performed the action, when known.

      - `AgentActor object`

        An agent acting under its own identity rather than a user's.

        - `type: optional "agent_actor"`

          default: agent_actor

        - `agent_id: string`

          The agent's ID, such as "cagt_01HX...".

      - `AdminAPIKeyActor object`

        - `type: optional "admin_api_key_actor"`

          default: admin_api_key_actor

        - `admin_api_key_id: string`

        - `ip_address: string`

        - `user_agent: string`

      - `ServiceAccountActor object`

        - `type: optional "service_account_actor"`

          default: service_account_actor

        - `ip_address: string`

        - `service_account_id: string`

        - `user_agent: string`

      - `ScimDirectorySyncActor object`

        - `type: optional "scim_directory_sync_actor"`

          default: scim_directory_sync_actor

        - `directory_id: string`

        - `workos_event_id: string`

        - `idp_connection_type: optional string or null`

      - `FederatedIdentityActor object`

        A federated external workload authenticated via a verified OIDC token.

        Carries the verified issuer, subject, and audience claims from the
        presented JWT.

        - `type: optional "federated_identity_actor"`

          default: federated_identity_actor

        - `issuer: string`

        - `subject: string`

        - `audience: optional array of string`

        - `ip_address: optional string or null`

        - `user_agent: optional string or null`

      - `FederatedActor object`

        An external identity asserted by a trusted provider — a cloud-provider
        gateway or a customer-registered federation issuer — acting without an
        Anthropic-provisioned account or service account.

        - `type: optional "federated_actor"`

          default: federated_actor

        - `provider: Aws or Azure or Gcp or Oidc`

          - `Aws object`

            Asserting party: the AWS account the organization is bound to.

            - `type: optional "aws"`

              default: aws

            - `account_id: string`

            - `signed_principal: string`

              The AWS-signed ARN of the IAM principal that requested the token.

          - `Azure object`

            Asserting party: the Azure subscription the organization is bound to.

            - `type: optional "azure"`

              default: azure

            - `subscription_id: string`

          - `Gcp object`

            Asserting party: the GCP project the organization is bound to.

            - `type: optional "gcp"`

              default: gcp

            - `project_number: string`

          - `Oidc object`

            Asserting party: a customer-registered OIDC federation issuer.

            - `type: optional "oidc"`

              default: oidc

            - `issuer: optional string or null`

              The federation issuer's URL. Null when the presented credential failed verification.

        - `ip_address: optional string or null`

        - `subject: optional string or null`

          The provider's verified identifier for the caller; its form depends on the provider.

        - `user_agent: optional string or null`

      - `AttestedDeviceActor object`

        An attested mobile device authenticated via Apple App Attest.

        - `type: optional "attested_device_actor"`

          default: attested_device_actor

        - `external_client_id: string`

        - `kid_hash: string`

        - `ip_address: optional string or null`

        - `user_agent: optional string or null`

    - `enabled: boolean`

      Whether the allowlist is on after the update.

    - `id: optional string`

      Unique identifier for the activity e.g. 'activity_abcd1234'

    - `created_at: optional string`

      When this activity occurred.

      format: date-time

    - `github_account_ids_added: optional array of number`

      Numeric GitHub IDs of the organization or user accounts that the update added to the allowlist. At most 1,000 entries.

    - `github_account_ids_removed: optional array of number`

      Numeric GitHub IDs of the organization or user accounts that the update removed from the allowlist. At most 1,000 entries.

    - `organization_id: optional string or null`

      Organization ID this activity is associated with

    - `organization_uuid: optional string or null`

      Organization UUID where the activity occurred. Null when the activity is not tied to an organization (for example, login and logout events or calls to the Compliance API).

  - `GitHubTokenImport object`

    A user attempted to import a personal GitHub access token for use with Claude Code. The `result` field indicates the outcome of the import (imported, rejected, or failed).

    - `type: optional "github_token_import"`

      default: github_token_import

    - `actor: APIActor or UserActor or UnauthenticatedUserActor or 9 more`

      - `APIActor object`

        - `type: optional "api_actor"`

          default: api_actor

        - `api_key_id: string`

        - `ip_address: string`

        - `user_agent: string`

      - `UserActor object`

        - `type: optional "user_actor"`

          default: user_actor

        - `email_address: string`

          format: email

        - `ip_address: string`

        - `user_agent: string`

        - `user_id: string`

      - `UnauthenticatedUserActor object`

        - `type: optional "unauthenticated_user_actor"`

          default: unauthenticated_user_actor

        - `ip_address: string`

        - `user_agent: string`

        - `unauthenticated_email_address: optional string or null`

          format: email

      - `AnthropicActor object`

        - `type: optional "anthropic_actor"`

          default: anthropic_actor

        - `email_address: optional string or null`

          format: email

      - `SystemActor object`

        Automated background processing performed by Anthropic systems, acting
        without a user or customer credential.

        - `type: optional "system_actor"`

          default: system_actor

        - `service: optional string or null`

          Name of the automated process that performed the action, when known.

      - `AgentActor object`

        An agent acting under its own identity rather than a user's.

        - `type: optional "agent_actor"`

          default: agent_actor

        - `agent_id: string`

          The agent's ID, such as "cagt_01HX...".

      - `AdminAPIKeyActor object`

        - `type: optional "admin_api_key_actor"`

          default: admin_api_key_actor

        - `admin_api_key_id: string`

        - `ip_address: string`

        - `user_agent: string`

      - `ServiceAccountActor object`

        - `type: optional "service_account_actor"`

          default: service_account_actor

        - `ip_address: string`

        - `service_account_id: string`

        - `user_agent: string`

      - `ScimDirectorySyncActor object`

        - `type: optional "scim_directory_sync_actor"`

          default: scim_directory_sync_actor

        - `directory_id: string`

        - `workos_event_id: string`

        - `idp_connection_type: optional string or null`

      - `FederatedIdentityActor object`

        A federated external workload authenticated via a verified OIDC token.

        Carries the verified issuer, subject, and audience claims from the
        presented JWT.

        - `type: optional "federated_identity_actor"`

          default: federated_identity_actor

        - `issuer: string`

        - `subject: string`

        - `audience: optional array of string`

        - `ip_address: optional string or null`

        - `user_agent: optional string or null`

      - `FederatedActor object`

        An external identity asserted by a trusted provider — a cloud-provider
        gateway or a customer-registered federation issuer — acting without an
        Anthropic-provisioned account or service account.

        - `type: optional "federated_actor"`

          default: federated_actor

        - `provider: Aws or Azure or Gcp or Oidc`

          - `Aws object`

            Asserting party: the AWS account the organization is bound to.

            - `type: optional "aws"`

              default: aws

            - `account_id: string`

            - `signed_principal: string`

              The AWS-signed ARN of the IAM principal that requested the token.

          - `Azure object`

            Asserting party: the Azure subscription the organization is bound to.

            - `type: optional "azure"`

              default: azure

            - `subscription_id: string`

          - `Gcp object`

            Asserting party: the GCP project the organization is bound to.

            - `type: optional "gcp"`

              default: gcp

            - `project_number: string`

          - `Oidc object`

            Asserting party: a customer-registered OIDC federation issuer.

            - `type: optional "oidc"`

              default: oidc

            - `issuer: optional string or null`

              The federation issuer's URL. Null when the presented credential failed verification.

        - `ip_address: optional string or null`

        - `subject: optional string or null`

          The provider's verified identifier for the caller; its form depends on the provider.

        - `user_agent: optional string or null`

      - `AttestedDeviceActor object`

        An attested mobile device authenticated via Apple App Attest.

        - `type: optional "attested_device_actor"`

          default: attested_device_actor

        - `external_client_id: string`

        - `kid_hash: string`

        - `ip_address: optional string or null`

        - `user_agent: optional string or null`

    - `result: "failed_internal" or "imported" or "rejected_feature_disabled" or 5 more`

      The outcome of the import.

      - `"failed_internal"`

      - `"imported"`

      - `"rejected_feature_disabled"`

      - `"rejected_invalid_credential"`

      - `"rejected_missing_repo_scope"`

      - `"rejected_tenant_not_ready"`

      - `"rejected_zdr_policy"`

      - `"unspecified"`

    - `source: string`

      How the token was imported.

    - `id: optional string`

      Unique identifier for the activity e.g. 'activity_abcd1234'

    - `created_at: optional string`

      When this activity occurred.

      format: date-time

    - `github_username: optional string or null`

      The GitHub username the imported token authenticates as, when known.

    - `granted_scopes: optional string or null`

      The scopes granted to the imported token, when available.

    - `organization_id: optional string or null`

      Organization ID this activity is associated with

    - `organization_uuid: optional string or null`

      Organization UUID where the activity occurred. Null when the activity is not tied to an organization (for example, login and logout events or calls to the Compliance API).

    - `token_fingerprint_sha256: optional string or null`

      Not populated.

  - `GitlabConfigurationCreated object`

    An organization admin created a self-managed GitLab configuration for syncing plugin marketplaces.

    - `type: optional "gitlab_configuration_created"`

      default: gitlab_configuration_created

    - `actor: APIActor or UserActor or UnauthenticatedUserActor or 9 more`

      - `APIActor object`

        - `type: optional "api_actor"`

          default: api_actor

        - `api_key_id: string`

        - `ip_address: string`

        - `user_agent: string`

      - `UserActor object`

        - `type: optional "user_actor"`

          default: user_actor

        - `email_address: string`

          format: email

        - `ip_address: string`

        - `user_agent: string`

        - `user_id: string`

      - `UnauthenticatedUserActor object`

        - `type: optional "unauthenticated_user_actor"`

          default: unauthenticated_user_actor

        - `ip_address: string`

        - `user_agent: string`

        - `unauthenticated_email_address: optional string or null`

          format: email

      - `AnthropicActor object`

        - `type: optional "anthropic_actor"`

          default: anthropic_actor

        - `email_address: optional string or null`

          format: email

      - `SystemActor object`

        Automated background processing performed by Anthropic systems, acting
        without a user or customer credential.

        - `type: optional "system_actor"`

          default: system_actor

        - `service: optional string or null`

          Name of the automated process that performed the action, when known.

      - `AgentActor object`

        An agent acting under its own identity rather than a user's.

        - `type: optional "agent_actor"`

          default: agent_actor

        - `agent_id: string`

          The agent's ID, such as "cagt_01HX...".

      - `AdminAPIKeyActor object`

        - `type: optional "admin_api_key_actor"`

          default: admin_api_key_actor

        - `admin_api_key_id: string`

        - `ip_address: string`

        - `user_agent: string`

      - `ServiceAccountActor object`

        - `type: optional "service_account_actor"`

          default: service_account_actor

        - `ip_address: string`

        - `service_account_id: string`

        - `user_agent: string`

      - `ScimDirectorySyncActor object`

        - `type: optional "scim_directory_sync_actor"`

          default: scim_directory_sync_actor

        - `directory_id: string`

        - `workos_event_id: string`

        - `idp_connection_type: optional string or null`

      - `FederatedIdentityActor object`

        A federated external workload authenticated via a verified OIDC token.

        Carries the verified issuer, subject, and audience claims from the
        presented JWT.

        - `type: optional "federated_identity_actor"`

          default: federated_identity_actor

        - `issuer: string`

        - `subject: string`

        - `audience: optional array of string`

        - `ip_address: optional string or null`

        - `user_agent: optional string or null`

      - `FederatedActor object`

        An external identity asserted by a trusted provider — a cloud-provider
        gateway or a customer-registered federation issuer — acting without an
        Anthropic-provisioned account or service account.

        - `type: optional "federated_actor"`

          default: federated_actor

        - `provider: Aws or Azure or Gcp or Oidc`

          - `Aws object`

            Asserting party: the AWS account the organization is bound to.

            - `type: optional "aws"`

              default: aws

            - `account_id: string`

            - `signed_principal: string`

              The AWS-signed ARN of the IAM principal that requested the token.

          - `Azure object`

            Asserting party: the Azure subscription the organization is bound to.

            - `type: optional "azure"`

              default: azure

            - `subscription_id: string`

          - `Gcp object`

            Asserting party: the GCP project the organization is bound to.

            - `type: optional "gcp"`

              default: gcp

            - `project_number: string`

          - `Oidc object`

            Asserting party: a customer-registered OIDC federation issuer.

            - `type: optional "oidc"`

              default: oidc

            - `issuer: optional string or null`

              The federation issuer's URL. Null when the presented credential failed verification.

        - `ip_address: optional string or null`

        - `subject: optional string or null`

          The provider's verified identifier for the caller; its form depends on the provider.

        - `user_agent: optional string or null`

      - `AttestedDeviceActor object`

        An attested mobile device authenticated via Apple App Attest.

        - `type: optional "attested_device_actor"`

          default: attested_device_actor

        - `external_client_id: string`

        - `kid_hash: string`

        - `ip_address: optional string or null`

        - `user_agent: optional string or null`

    - `gitlab_configuration_id: string`

      ID of the GitLab configuration

    - `id: optional string`

      Unique identifier for the activity e.g. 'activity_abcd1234'

    - `created_at: optional string`

      When this activity occurred.

      format: date-time

    - `display_name: optional string or null`

      Display name given to the configuration

    - `hostname: optional string or null`

      Hostname of the GitLab instance

    - `organization_id: optional string or null`

      Organization ID this activity is associated with

    - `organization_uuid: optional string or null`

      Organization UUID where the activity occurred. Null when the activity is not tied to an organization (for example, login and logout events or calls to the Compliance API).

    - `port: optional number or null`

      Custom port, if not the HTTPS default

  - `GitlabConfigurationDeleted object`

    An organization admin deleted a self-managed GitLab configuration.

    - `type: optional "gitlab_configuration_deleted"`

      default: gitlab_configuration_deleted

    - `actor: APIActor or UserActor or UnauthenticatedUserActor or 9 more`

      - `APIActor object`

        - `type: optional "api_actor"`

          default: api_actor

        - `api_key_id: string`

        - `ip_address: string`

        - `user_agent: string`

      - `UserActor object`

        - `type: optional "user_actor"`

          default: user_actor

        - `email_address: string`

          format: email

        - `ip_address: string`

        - `user_agent: string`

        - `user_id: string`

      - `UnauthenticatedUserActor object`

        - `type: optional "unauthenticated_user_actor"`

          default: unauthenticated_user_actor

        - `ip_address: string`

        - `user_agent: string`

        - `unauthenticated_email_address: optional string or null`

          format: email

      - `AnthropicActor object`

        - `type: optional "anthropic_actor"`

          default: anthropic_actor

        - `email_address: optional string or null`

          format: email

      - `SystemActor object`

        Automated background processing performed by Anthropic systems, acting
        without a user or customer credential.

        - `type: optional "system_actor"`

          default: system_actor

        - `service: optional string or null`

          Name of the automated process that performed the action, when known.

      - `AgentActor object`

        An agent acting under its own identity rather than a user's.

        - `type: optional "agent_actor"`

          default: agent_actor

        - `agent_id: string`

          The agent's ID, such as "cagt_01HX...".

      - `AdminAPIKeyActor object`

        - `type: optional "admin_api_key_actor"`

          default: admin_api_key_actor

        - `admin_api_key_id: string`

        - `ip_address: string`

        - `user_agent: string`

      - `ServiceAccountActor object`

        - `type: optional "service_account_actor"`

          default: service_account_actor

        - `ip_address: string`

        - `service_account_id: string`

        - `user_agent: string`

      - `ScimDirectorySyncActor object`

        - `type: optional "scim_directory_sync_actor"`

          default: scim_directory_sync_actor

        - `directory_id: string`

        - `workos_event_id: string`

        - `idp_connection_type: optional string or null`

      - `FederatedIdentityActor object`

        A federated external workload authenticated via a verified OIDC token.

        Carries the verified issuer, subject, and audience claims from the
        presented JWT.

        - `type: optional "federated_identity_actor"`

          default: federated_identity_actor

        - `issuer: string`

        - `subject: string`

        - `audience: optional array of string`

        - `ip_address: optional string or null`

        - `user_agent: optional string or null`

      - `FederatedActor object`

        An external identity asserted by a trusted provider — a cloud-provider
        gateway or a customer-registered federation issuer — acting without an
        Anthropic-provisioned account or service account.

        - `type: optional "federated_actor"`

          default: federated_actor

        - `provider: Aws or Azure or Gcp or Oidc`

          - `Aws object`

            Asserting party: the AWS account the organization is bound to.

            - `type: optional "aws"`

              default: aws

            - `account_id: string`

            - `signed_principal: string`

              The AWS-signed ARN of the IAM principal that requested the token.

          - `Azure object`

            Asserting party: the Azure subscription the organization is bound to.

            - `type: optional "azure"`

              default: azure

            - `subscription_id: string`

          - `Gcp object`

            Asserting party: the GCP project the organization is bound to.

            - `type: optional "gcp"`

              default: gcp

            - `project_number: string`

          - `Oidc object`

            Asserting party: a customer-registered OIDC federation issuer.

            - `type: optional "oidc"`

              default: oidc

            - `issuer: optional string or null`

              The federation issuer's URL. Null when the presented credential failed verification.

        - `ip_address: optional string or null`

        - `subject: optional string or null`

          The provider's verified identifier for the caller; its form depends on the provider.

        - `user_agent: optional string or null`

      - `AttestedDeviceActor object`

        An attested mobile device authenticated via Apple App Attest.

        - `type: optional "attested_device_actor"`

          default: attested_device_actor

        - `external_client_id: string`

        - `kid_hash: string`

        - `ip_address: optional string or null`

        - `user_agent: optional string or null`

    - `gitlab_configuration_id: string`

      ID of the GitLab configuration

    - `id: optional string`

      Unique identifier for the activity e.g. 'activity_abcd1234'

    - `created_at: optional string`

      When this activity occurred.

      format: date-time

    - `display_name: optional string or null`

      Display name the configuration had when deleted

    - `hostname: optional string or null`

      Hostname of the GitLab instance

    - `organization_id: optional string or null`

      Organization ID this activity is associated with

    - `organization_uuid: optional string or null`

      Organization UUID where the activity occurred. Null when the activity is not tied to an organization (for example, login and logout events or calls to the Compliance API).

    - `port: optional number or null`

      Custom port, if not the HTTPS default

  - `GitlabConfigurationUpdated object`

    An organization admin updated a self-managed GitLab configuration. Previous/new field pairs are recorded only for settings that changed in the update; secret credentials are never recorded, only whether they were replaced.

    - `type: optional "gitlab_configuration_updated"`

      default: gitlab_configuration_updated

    - `actor: APIActor or UserActor or UnauthenticatedUserActor or 9 more`

      - `APIActor object`

        - `type: optional "api_actor"`

          default: api_actor

        - `api_key_id: string`

        - `ip_address: string`

        - `user_agent: string`

      - `UserActor object`

        - `type: optional "user_actor"`

          default: user_actor

        - `email_address: string`

          format: email

        - `ip_address: string`

        - `user_agent: string`

        - `user_id: string`

      - `UnauthenticatedUserActor object`

        - `type: optional "unauthenticated_user_actor"`

          default: unauthenticated_user_actor

        - `ip_address: string`

        - `user_agent: string`

        - `unauthenticated_email_address: optional string or null`

          format: email

      - `AnthropicActor object`

        - `type: optional "anthropic_actor"`

          default: anthropic_actor

        - `email_address: optional string or null`

          format: email

      - `SystemActor object`

        Automated background processing performed by Anthropic systems, acting
        without a user or customer credential.

        - `type: optional "system_actor"`

          default: system_actor

        - `service: optional string or null`

          Name of the automated process that performed the action, when known.

      - `AgentActor object`

        An agent acting under its own identity rather than a user's.

        - `type: optional "agent_actor"`

          default: agent_actor

        - `agent_id: string`

          The agent's ID, such as "cagt_01HX...".

      - `AdminAPIKeyActor object`

        - `type: optional "admin_api_key_actor"`

          default: admin_api_key_actor

        - `admin_api_key_id: string`

        - `ip_address: string`

        - `user_agent: string`

      - `ServiceAccountActor object`

        - `type: optional "service_account_actor"`

          default: service_account_actor

        - `ip_address: string`

        - `service_account_id: string`

        - `user_agent: string`

      - `ScimDirectorySyncActor object`

        - `type: optional "scim_directory_sync_actor"`

          default: scim_directory_sync_actor

        - `directory_id: string`

        - `workos_event_id: string`

        - `idp_connection_type: optional string or null`

      - `FederatedIdentityActor object`

        A federated external workload authenticated via a verified OIDC token.

        Carries the verified issuer, subject, and audience claims from the
        presented JWT.

        - `type: optional "federated_identity_actor"`

          default: federated_identity_actor

        - `issuer: string`

        - `subject: string`

        - `audience: optional array of string`

        - `ip_address: optional string or null`

        - `user_agent: optional string or null`

      - `FederatedActor object`

        An external identity asserted by a trusted provider — a cloud-provider
        gateway or a customer-registered federation issuer — acting without an
        Anthropic-provisioned account or service account.

        - `type: optional "federated_actor"`

          default: federated_actor

        - `provider: Aws or Azure or Gcp or Oidc`

          - `Aws object`

            Asserting party: the AWS account the organization is bound to.

            - `type: optional "aws"`

              default: aws

            - `account_id: string`

            - `signed_principal: string`

              The AWS-signed ARN of the IAM principal that requested the token.

          - `Azure object`

            Asserting party: the Azure subscription the organization is bound to.

            - `type: optional "azure"`

              default: azure

            - `subscription_id: string`

          - `Gcp object`

            Asserting party: the GCP project the organization is bound to.

            - `type: optional "gcp"`

              default: gcp

            - `project_number: string`

          - `Oidc object`

            Asserting party: a customer-registered OIDC federation issuer.

            - `type: optional "oidc"`

              default: oidc

            - `issuer: optional string or null`

              The federation issuer's URL. Null when the presented credential failed verification.

        - `ip_address: optional string or null`

        - `subject: optional string or null`

          The provider's verified identifier for the caller; its form depends on the provider.

        - `user_agent: optional string or null`

      - `AttestedDeviceActor object`

        An attested mobile device authenticated via Apple App Attest.

        - `type: optional "attested_device_actor"`

          default: attested_device_actor

        - `external_client_id: string`

        - `kid_hash: string`

        - `ip_address: optional string or null`

        - `user_agent: optional string or null`

    - `gitlab_configuration_id: string`

      ID of the GitLab configuration

    - `id: optional string`

      Unique identifier for the activity e.g. 'activity_abcd1234'

    - `access_token_updated: optional boolean or null`

      Whether the access token was replaced in this update

    - `created_at: optional string`

      When this activity occurred.

      format: date-time

    - `custom_ca_certificate_updated: optional boolean or null`

      Whether the custom CA certificate was replaced in this update

    - `display_name: optional string or null`

      New display name, when it changed

    - `hostname: optional string or null`

      Hostname of the GitLab instance (immutable; included for context)

    - `is_active: optional boolean or null`

      New active state, when it changed

    - `organization_id: optional string or null`

      Organization ID this activity is associated with

    - `organization_uuid: optional string or null`

      Organization UUID where the activity occurred. Null when the activity is not tied to an organization (for example, login and logout events or calls to the Compliance API).

    - `port: optional number or null`

      New port, when it changed

    - `previous_display_name: optional string or null`

      Display name before the change, when it changed

    - `previous_is_active: optional boolean or null`

      Active state before the change, when it changed

    - `previous_port: optional number or null`

      Port before the change, when it changed

  - `ClaudeGdriveIntegrationCreated object`

    A Google Drive integration was enabled for the organization.

    - `type: optional "claude_gdrive_integration_created"`

      default: claude_gdrive_integration_created

    - `actor: APIActor or UserActor or UnauthenticatedUserActor or 9 more`

      - `APIActor object`

        - `type: optional "api_actor"`

          default: api_actor

        - `api_key_id: string`

        - `ip_address: string`

        - `user_agent: string`

      - `UserActor object`

        - `type: optional "user_actor"`

          default: user_actor

        - `email_address: string`

          format: email

        - `ip_address: string`

        - `user_agent: string`

        - `user_id: string`

      - `UnauthenticatedUserActor object`

        - `type: optional "unauthenticated_user_actor"`

          default: unauthenticated_user_actor

        - `ip_address: string`

        - `user_agent: string`

        - `unauthenticated_email_address: optional string or null`

          format: email

      - `AnthropicActor object`

        - `type: optional "anthropic_actor"`

          default: anthropic_actor

        - `email_address: optional string or null`

          format: email

      - `SystemActor object`

        Automated background processing performed by Anthropic systems, acting
        without a user or customer credential.

        - `type: optional "system_actor"`

          default: system_actor

        - `service: optional string or null`

          Name of the automated process that performed the action, when known.

      - `AgentActor object`

        An agent acting under its own identity rather than a user's.

        - `type: optional "agent_actor"`

          default: agent_actor

        - `agent_id: string`

          The agent's ID, such as "cagt_01HX...".

      - `AdminAPIKeyActor object`

        - `type: optional "admin_api_key_actor"`

          default: admin_api_key_actor

        - `admin_api_key_id: string`

        - `ip_address: string`

        - `user_agent: string`

      - `ServiceAccountActor object`

        - `type: optional "service_account_actor"`

          default: service_account_actor

        - `ip_address: string`

        - `service_account_id: string`

        - `user_agent: string`

      - `ScimDirectorySyncActor object`

        - `type: optional "scim_directory_sync_actor"`

          default: scim_directory_sync_actor

        - `directory_id: string`

        - `workos_event_id: string`

        - `idp_connection_type: optional string or null`

      - `FederatedIdentityActor object`

        A federated external workload authenticated via a verified OIDC token.

        Carries the verified issuer, subject, and audience claims from the
        presented JWT.

        - `type: optional "federated_identity_actor"`

          default: federated_identity_actor

        - `issuer: string`

        - `subject: string`

        - `audience: optional array of string`

        - `ip_address: optional string or null`

        - `user_agent: optional string or null`

      - `FederatedActor object`

        An external identity asserted by a trusted provider — a cloud-provider
        gateway or a customer-registered federation issuer — acting without an
        Anthropic-provisioned account or service account.

        - `type: optional "federated_actor"`

          default: federated_actor

        - `provider: Aws or Azure or Gcp or Oidc`

          - `Aws object`

            Asserting party: the AWS account the organization is bound to.

            - `type: optional "aws"`

              default: aws

            - `account_id: string`

            - `signed_principal: string`

              The AWS-signed ARN of the IAM principal that requested the token.

          - `Azure object`

            Asserting party: the Azure subscription the organization is bound to.

            - `type: optional "azure"`

              default: azure

            - `subscription_id: string`

          - `Gcp object`

            Asserting party: the GCP project the organization is bound to.

            - `type: optional "gcp"`

              default: gcp

            - `project_number: string`

          - `Oidc object`

            Asserting party: a customer-registered OIDC federation issuer.

            - `type: optional "oidc"`

              default: oidc

            - `issuer: optional string or null`

              The federation issuer's URL. Null when the presented credential failed verification.

        - `ip_address: optional string or null`

        - `subject: optional string or null`

          The provider's verified identifier for the caller; its form depends on the provider.

        - `user_agent: optional string or null`

      - `AttestedDeviceActor object`

        An attested mobile device authenticated via Apple App Attest.

        - `type: optional "attested_device_actor"`

          default: attested_device_actor

        - `external_client_id: string`

        - `kid_hash: string`

        - `ip_address: optional string or null`

        - `user_agent: optional string or null`

    - `integration_id: string`

      Tagged ID of the Google Drive integration, e.g. "claude_sync_source_01HX...".

    - `id: optional string`

      Unique identifier for the activity e.g. 'activity_abcd1234'

    - `attestations: optional array of object`

      Legal attestations given with this change, such as "safe_for_phi"; empty when the request carried none.

      - `type: string`

        Attestation type, such as "safe_for_phi" (acceptance of the HIPAA notice shown for the change).

      - `content_hash: string`

        Digest of the legal text that was accepted, identifying its version, as the actor's client reported it (not verified against a known document).

    - `created_at: optional string`

      When this activity occurred.

      format: date-time

    - `folder_id: optional string or null`

      Identifier of the Google Drive folder the integration is connected to, when known.

    - `organization_id: optional string or null`

      Organization ID this activity is associated with

    - `organization_uuid: optional string or null`

      Organization UUID where the activity occurred. Null when the activity is not tied to an organization (for example, login and logout events or calls to the Compliance API).

  - `ClaudeGdriveIntegrationDeleted object`

    A Google Drive integration was disabled for the organization.

    - `type: optional "claude_gdrive_integration_deleted"`

      default: claude_gdrive_integration_deleted

    - `actor: APIActor or UserActor or UnauthenticatedUserActor or 9 more`

      - `APIActor object`

        - `type: optional "api_actor"`

          default: api_actor

        - `api_key_id: string`

        - `ip_address: string`

        - `user_agent: string`

      - `UserActor object`

        - `type: optional "user_actor"`

          default: user_actor

        - `email_address: string`

          format: email

        - `ip_address: string`

        - `user_agent: string`

        - `user_id: string`

      - `UnauthenticatedUserActor object`

        - `type: optional "unauthenticated_user_actor"`

          default: unauthenticated_user_actor

        - `ip_address: string`

        - `user_agent: string`

        - `unauthenticated_email_address: optional string or null`

          format: email

      - `AnthropicActor object`

        - `type: optional "anthropic_actor"`

          default: anthropic_actor

        - `email_address: optional string or null`

          format: email

      - `SystemActor object`

        Automated background processing performed by Anthropic systems, acting
        without a user or customer credential.

        - `type: optional "system_actor"`

          default: system_actor

        - `service: optional string or null`

          Name of the automated process that performed the action, when known.

      - `AgentActor object`

        An agent acting under its own identity rather than a user's.

        - `type: optional "agent_actor"`

          default: agent_actor

        - `agent_id: string`

          The agent's ID, such as "cagt_01HX...".

      - `AdminAPIKeyActor object`

        - `type: optional "admin_api_key_actor"`

          default: admin_api_key_actor

        - `admin_api_key_id: string`

        - `ip_address: string`

        - `user_agent: string`

      - `ServiceAccountActor object`

        - `type: optional "service_account_actor"`

          default: service_account_actor

        - `ip_address: string`

        - `service_account_id: string`

        - `user_agent: string`

      - `ScimDirectorySyncActor object`

        - `type: optional "scim_directory_sync_actor"`

          default: scim_directory_sync_actor

        - `directory_id: string`

        - `workos_event_id: string`

        - `idp_connection_type: optional string or null`

      - `FederatedIdentityActor object`

        A federated external workload authenticated via a verified OIDC token.

        Carries the verified issuer, subject, and audience claims from the
        presented JWT.

        - `type: optional "federated_identity_actor"`

          default: federated_identity_actor

        - `issuer: string`

        - `subject: string`

        - `audience: optional array of string`

        - `ip_address: optional string or null`

        - `user_agent: optional string or null`

      - `FederatedActor object`

        An external identity asserted by a trusted provider — a cloud-provider
        gateway or a customer-registered federation issuer — acting without an
        Anthropic-provisioned account or service account.

        - `type: optional "federated_actor"`

          default: federated_actor

        - `provider: Aws or Azure or Gcp or Oidc`

          - `Aws object`

            Asserting party: the AWS account the organization is bound to.

            - `type: optional "aws"`

              default: aws

            - `account_id: string`

            - `signed_principal: string`

              The AWS-signed ARN of the IAM principal that requested the token.

          - `Azure object`

            Asserting party: the Azure subscription the organization is bound to.

            - `type: optional "azure"`

              default: azure

            - `subscription_id: string`

          - `Gcp object`

            Asserting party: the GCP project the organization is bound to.

            - `type: optional "gcp"`

              default: gcp

            - `project_number: string`

          - `Oidc object`

            Asserting party: a customer-registered OIDC federation issuer.

            - `type: optional "oidc"`

              default: oidc

            - `issuer: optional string or null`

              The federation issuer's URL. Null when the presented credential failed verification.

        - `ip_address: optional string or null`

        - `subject: optional string or null`

          The provider's verified identifier for the caller; its form depends on the provider.

        - `user_agent: optional string or null`

      - `AttestedDeviceActor object`

        An attested mobile device authenticated via Apple App Attest.

        - `type: optional "attested_device_actor"`

          default: attested_device_actor

        - `external_client_id: string`

        - `kid_hash: string`

        - `ip_address: optional string or null`

        - `user_agent: optional string or null`

    - `integration_id: string`

      Tagged ID of the Google Drive integration, e.g. "claude_sync_source_01HX...".

    - `id: optional string`

      Unique identifier for the activity e.g. 'activity_abcd1234'

    - `created_at: optional string`

      When this activity occurred.

      format: date-time

    - `folder_id: optional string or null`

      Identifier of the Google Drive folder the integration was connected to, when known.

    - `organization_id: optional string or null`

      Organization ID this activity is associated with

    - `organization_uuid: optional string or null`

      Organization UUID where the activity occurred. Null when the activity is not tied to an organization (for example, login and logout events or calls to the Compliance API).

  - `ClaudeGdriveIntegrationUpdated object`

    A Google Drive integration's configuration was updated.

    - `type: optional "claude_gdrive_integration_updated"`

      default: claude_gdrive_integration_updated

    - `actor: APIActor or UserActor or UnauthenticatedUserActor or 9 more`

      - `APIActor object`

        - `type: optional "api_actor"`

          default: api_actor

        - `api_key_id: string`

        - `ip_address: string`

        - `user_agent: string`

      - `UserActor object`

        - `type: optional "user_actor"`

          default: user_actor

        - `email_address: string`

          format: email

        - `ip_address: string`

        - `user_agent: string`

        - `user_id: string`

      - `UnauthenticatedUserActor object`

        - `type: optional "unauthenticated_user_actor"`

          default: unauthenticated_user_actor

        - `ip_address: string`

        - `user_agent: string`

        - `unauthenticated_email_address: optional string or null`

          format: email

      - `AnthropicActor object`

        - `type: optional "anthropic_actor"`

          default: anthropic_actor

        - `email_address: optional string or null`

          format: email

      - `SystemActor object`

        Automated background processing performed by Anthropic systems, acting
        without a user or customer credential.

        - `type: optional "system_actor"`

          default: system_actor

        - `service: optional string or null`

          Name of the automated process that performed the action, when known.

      - `AgentActor object`

        An agent acting under its own identity rather than a user's.

        - `type: optional "agent_actor"`

          default: agent_actor

        - `agent_id: string`

          The agent's ID, such as "cagt_01HX...".

      - `AdminAPIKeyActor object`

        - `type: optional "admin_api_key_actor"`

          default: admin_api_key_actor

        - `admin_api_key_id: string`

        - `ip_address: string`

        - `user_agent: string`

      - `ServiceAccountActor object`

        - `type: optional "service_account_actor"`

          default: service_account_actor

        - `ip_address: string`

        - `service_account_id: string`

        - `user_agent: string`

      - `ScimDirectorySyncActor object`

        - `type: optional "scim_directory_sync_actor"`

          default: scim_directory_sync_actor

        - `directory_id: string`

        - `workos_event_id: string`

        - `idp_connection_type: optional string or null`

      - `FederatedIdentityActor object`

        A federated external workload authenticated via a verified OIDC token.

        Carries the verified issuer, subject, and audience claims from the
        presented JWT.

        - `type: optional "federated_identity_actor"`

          default: federated_identity_actor

        - `issuer: string`

        - `subject: string`

        - `audience: optional array of string`

        - `ip_address: optional string or null`

        - `user_agent: optional string or null`

      - `FederatedActor object`

        An external identity asserted by a trusted provider — a cloud-provider
        gateway or a customer-registered federation issuer — acting without an
        Anthropic-provisioned account or service account.

        - `type: optional "federated_actor"`

          default: federated_actor

        - `provider: Aws or Azure or Gcp or Oidc`

          - `Aws object`

            Asserting party: the AWS account the organization is bound to.

            - `type: optional "aws"`

              default: aws

            - `account_id: string`

            - `signed_principal: string`

              The AWS-signed ARN of the IAM principal that requested the token.

          - `Azure object`

            Asserting party: the Azure subscription the organization is bound to.

            - `type: optional "azure"`

              default: azure

            - `subscription_id: string`

          - `Gcp object`

            Asserting party: the GCP project the organization is bound to.

            - `type: optional "gcp"`

              default: gcp

            - `project_number: string`

          - `Oidc object`

            Asserting party: a customer-registered OIDC federation issuer.

            - `type: optional "oidc"`

              default: oidc

            - `issuer: optional string or null`

              The federation issuer's URL. Null when the presented credential failed verification.

        - `ip_address: optional string or null`

        - `subject: optional string or null`

          The provider's verified identifier for the caller; its form depends on the provider.

        - `user_agent: optional string or null`

      - `AttestedDeviceActor object`

        An attested mobile device authenticated via Apple App Attest.

        - `type: optional "attested_device_actor"`

          default: attested_device_actor

        - `external_client_id: string`

        - `kid_hash: string`

        - `ip_address: optional string or null`

        - `user_agent: optional string or null`

    - `integration_id: string`

      Tagged ID of the Google Drive integration, e.g. "claude_sync_source_01HX...".

    - `id: optional string`

      Unique identifier for the activity e.g. 'activity_abcd1234'

    - `created_at: optional string`

      When this activity occurred.

      format: date-time

    - `folder_id: optional string or null`

      Identifier of the Google Drive folder the integration is connected to, when known.

    - `organization_id: optional string or null`

      Organization ID this activity is associated with

    - `organization_uuid: optional string or null`

      Organization UUID where the activity occurred. Null when the activity is not tied to an organization (for example, login and logout events or calls to the Compliance API).

  - `GroupCreated object`

    A group was created (RBAC admin or SCIM provisioning).

    - `type: optional "group_created"`

      default: group_created

    - `actor: APIActor or UserActor or UnauthenticatedUserActor or 9 more`

      - `APIActor object`

        - `type: optional "api_actor"`

          default: api_actor

        - `api_key_id: string`

        - `ip_address: string`

        - `user_agent: string`

      - `UserActor object`

        - `type: optional "user_actor"`

          default: user_actor

        - `email_address: string`

          format: email

        - `ip_address: string`

        - `user_agent: string`

        - `user_id: string`

      - `UnauthenticatedUserActor object`

        - `type: optional "unauthenticated_user_actor"`

          default: unauthenticated_user_actor

        - `ip_address: string`

        - `user_agent: string`

        - `unauthenticated_email_address: optional string or null`

          format: email

      - `AnthropicActor object`

        - `type: optional "anthropic_actor"`

          default: anthropic_actor

        - `email_address: optional string or null`

          format: email

      - `SystemActor object`

        Automated background processing performed by Anthropic systems, acting
        without a user or customer credential.

        - `type: optional "system_actor"`

          default: system_actor

        - `service: optional string or null`

          Name of the automated process that performed the action, when known.

      - `AgentActor object`

        An agent acting under its own identity rather than a user's.

        - `type: optional "agent_actor"`

          default: agent_actor

        - `agent_id: string`

          The agent's ID, such as "cagt_01HX...".

      - `AdminAPIKeyActor object`

        - `type: optional "admin_api_key_actor"`

          default: admin_api_key_actor

        - `admin_api_key_id: string`

        - `ip_address: string`

        - `user_agent: string`

      - `ServiceAccountActor object`

        - `type: optional "service_account_actor"`

          default: service_account_actor

        - `ip_address: string`

        - `service_account_id: string`

        - `user_agent: string`

      - `ScimDirectorySyncActor object`

        - `type: optional "scim_directory_sync_actor"`

          default: scim_directory_sync_actor

        - `directory_id: string`

        - `workos_event_id: string`

        - `idp_connection_type: optional string or null`

      - `FederatedIdentityActor object`

        A federated external workload authenticated via a verified OIDC token.

        Carries the verified issuer, subject, and audience claims from the
        presented JWT.

        - `type: optional "federated_identity_actor"`

          default: federated_identity_actor

        - `issuer: string`

        - `subject: string`

        - `audience: optional array of string`

        - `ip_address: optional string or null`

        - `user_agent: optional string or null`

      - `FederatedActor object`

        An external identity asserted by a trusted provider — a cloud-provider
        gateway or a customer-registered federation issuer — acting without an
        Anthropic-provisioned account or service account.

        - `type: optional "federated_actor"`

          default: federated_actor

        - `provider: Aws or Azure or Gcp or Oidc`

          - `Aws object`

            Asserting party: the AWS account the organization is bound to.

            - `type: optional "aws"`

              default: aws

            - `account_id: string`

            - `signed_principal: string`

              The AWS-signed ARN of the IAM principal that requested the token.

          - `Azure object`

            Asserting party: the Azure subscription the organization is bound to.

            - `type: optional "azure"`

              default: azure

            - `subscription_id: string`

          - `Gcp object`

            Asserting party: the GCP project the organization is bound to.

            - `type: optional "gcp"`

              default: gcp

            - `project_number: string`

          - `Oidc object`

            Asserting party: a customer-registered OIDC federation issuer.

            - `type: optional "oidc"`

              default: oidc

            - `issuer: optional string or null`

              The federation issuer's URL. Null when the presented credential failed verification.

        - `ip_address: optional string or null`

        - `subject: optional string or null`

          The provider's verified identifier for the caller; its form depends on the provider.

        - `user_agent: optional string or null`

      - `AttestedDeviceActor object`

        An attested mobile device authenticated via Apple App Attest.

        - `type: optional "attested_device_actor"`

          default: attested_device_actor

        - `external_client_id: string`

        - `kid_hash: string`

        - `ip_address: optional string or null`

        - `user_agent: optional string or null`

    - `group_id: string`

      Tagged ID of the created group

    - `group_name: string`

      Name of the created group

    - `id: optional string`

      Unique identifier for the activity e.g. 'activity_abcd1234'

    - `created_at: optional string`

      When this activity occurred.

      format: date-time

    - `organization_id: optional string or null`

      Organization ID this activity is associated with

    - `organization_uuid: optional string or null`

      Organization UUID where the activity occurred. Null when the activity is not tied to an organization (for example, login and logout events or calls to the Compliance API).

  - `GroupDeleted object`

    A group was deleted (RBAC admin or SCIM provisioning).

    - `type: optional "group_deleted"`

      default: group_deleted

    - `actor: APIActor or UserActor or UnauthenticatedUserActor or 9 more`

      - `APIActor object`

        - `type: optional "api_actor"`

          default: api_actor

        - `api_key_id: string`

        - `ip_address: string`

        - `user_agent: string`

      - `UserActor object`

        - `type: optional "user_actor"`

          default: user_actor

        - `email_address: string`

          format: email

        - `ip_address: string`

        - `user_agent: string`

        - `user_id: string`

      - `UnauthenticatedUserActor object`

        - `type: optional "unauthenticated_user_actor"`

          default: unauthenticated_user_actor

        - `ip_address: string`

        - `user_agent: string`

        - `unauthenticated_email_address: optional string or null`

          format: email

      - `AnthropicActor object`

        - `type: optional "anthropic_actor"`

          default: anthropic_actor

        - `email_address: optional string or null`

          format: email

      - `SystemActor object`

        Automated background processing performed by Anthropic systems, acting
        without a user or customer credential.

        - `type: optional "system_actor"`

          default: system_actor

        - `service: optional string or null`

          Name of the automated process that performed the action, when known.

      - `AgentActor object`

        An agent acting under its own identity rather than a user's.

        - `type: optional "agent_actor"`

          default: agent_actor

        - `agent_id: string`

          The agent's ID, such as "cagt_01HX...".

      - `AdminAPIKeyActor object`

        - `type: optional "admin_api_key_actor"`

          default: admin_api_key_actor

        - `admin_api_key_id: string`

        - `ip_address: string`

        - `user_agent: string`

      - `ServiceAccountActor object`

        - `type: optional "service_account_actor"`

          default: service_account_actor

        - `ip_address: string`

        - `service_account_id: string`

        - `user_agent: string`

      - `ScimDirectorySyncActor object`

        - `type: optional "scim_directory_sync_actor"`

          default: scim_directory_sync_actor

        - `directory_id: string`

        - `workos_event_id: string`

        - `idp_connection_type: optional string or null`

      - `FederatedIdentityActor object`

        A federated external workload authenticated via a verified OIDC token.

        Carries the verified issuer, subject, and audience claims from the
        presented JWT.

        - `type: optional "federated_identity_actor"`

          default: federated_identity_actor

        - `issuer: string`

        - `subject: string`

        - `audience: optional array of string`

        - `ip_address: optional string or null`

        - `user_agent: optional string or null`

      - `FederatedActor object`

        An external identity asserted by a trusted provider — a cloud-provider
        gateway or a customer-registered federation issuer — acting without an
        Anthropic-provisioned account or service account.

        - `type: optional "federated_actor"`

          default: federated_actor

        - `provider: Aws or Azure or Gcp or Oidc`

          - `Aws object`

            Asserting party: the AWS account the organization is bound to.

            - `type: optional "aws"`

              default: aws

            - `account_id: string`

            - `signed_principal: string`

              The AWS-signed ARN of the IAM principal that requested the token.

          - `Azure object`

            Asserting party: the Azure subscription the organization is bound to.

            - `type: optional "azure"`

              default: azure

            - `subscription_id: string`

          - `Gcp object`

            Asserting party: the GCP project the organization is bound to.

            - `type: optional "gcp"`

              default: gcp

            - `project_number: string`

          - `Oidc object`

            Asserting party: a customer-registered OIDC federation issuer.

            - `type: optional "oidc"`

              default: oidc

            - `issuer: optional string or null`

              The federation issuer's URL. Null when the presented credential failed verification.

        - `ip_address: optional string or null`

        - `subject: optional string or null`

          The provider's verified identifier for the caller; its form depends on the provider.

        - `user_agent: optional string or null`

      - `AttestedDeviceActor object`

        An attested mobile device authenticated via Apple App Attest.

        - `type: optional "attested_device_actor"`

          default: attested_device_actor

        - `external_client_id: string`

        - `kid_hash: string`

        - `ip_address: optional string or null`

        - `user_agent: optional string or null`

    - `group_id: string`

      Tagged ID of the deleted group

    - `id: optional string`

      Unique identifier for the activity e.g. 'activity_abcd1234'

    - `created_at: optional string`

      When this activity occurred.

      format: date-time

    - `organization_id: optional string or null`

      Organization ID this activity is associated with

    - `organization_uuid: optional string or null`

      Organization UUID where the activity occurred. Null when the activity is not tied to an organization (for example, login and logout events or calls to the Compliance API).

  - `GroupListViewed object`

    Admin viewed the list of RBAC groups.

    - `type: optional "group_list_viewed"`

      default: group_list_viewed

    - `actor: APIActor or UserActor or UnauthenticatedUserActor or 9 more`

      - `APIActor object`

        - `type: optional "api_actor"`

          default: api_actor

        - `api_key_id: string`

        - `ip_address: string`

        - `user_agent: string`

      - `UserActor object`

        - `type: optional "user_actor"`

          default: user_actor

        - `email_address: string`

          format: email

        - `ip_address: string`

        - `user_agent: string`

        - `user_id: string`

      - `UnauthenticatedUserActor object`

        - `type: optional "unauthenticated_user_actor"`

          default: unauthenticated_user_actor

        - `ip_address: string`

        - `user_agent: string`

        - `unauthenticated_email_address: optional string or null`

          format: email

      - `AnthropicActor object`

        - `type: optional "anthropic_actor"`

          default: anthropic_actor

        - `email_address: optional string or null`

          format: email

      - `SystemActor object`

        Automated background processing performed by Anthropic systems, acting
        without a user or customer credential.

        - `type: optional "system_actor"`

          default: system_actor

        - `service: optional string or null`

          Name of the automated process that performed the action, when known.

      - `AgentActor object`

        An agent acting under its own identity rather than a user's.

        - `type: optional "agent_actor"`

          default: agent_actor

        - `agent_id: string`

          The agent's ID, such as "cagt_01HX...".

      - `AdminAPIKeyActor object`

        - `type: optional "admin_api_key_actor"`

          default: admin_api_key_actor

        - `admin_api_key_id: string`

        - `ip_address: string`

        - `user_agent: string`

      - `ServiceAccountActor object`

        - `type: optional "service_account_actor"`

          default: service_account_actor

        - `ip_address: string`

        - `service_account_id: string`

        - `user_agent: string`

      - `ScimDirectorySyncActor object`

        - `type: optional "scim_directory_sync_actor"`

          default: scim_directory_sync_actor

        - `directory_id: string`

        - `workos_event_id: string`

        - `idp_connection_type: optional string or null`

      - `FederatedIdentityActor object`

        A federated external workload authenticated via a verified OIDC token.

        Carries the verified issuer, subject, and audience claims from the
        presented JWT.

        - `type: optional "federated_identity_actor"`

          default: federated_identity_actor

        - `issuer: string`

        - `subject: string`

        - `audience: optional array of string`

        - `ip_address: optional string or null`

        - `user_agent: optional string or null`

      - `FederatedActor object`

        An external identity asserted by a trusted provider — a cloud-provider
        gateway or a customer-registered federation issuer — acting without an
        Anthropic-provisioned account or service account.

        - `type: optional "federated_actor"`

          default: federated_actor

        - `provider: Aws or Azure or Gcp or Oidc`

          - `Aws object`

            Asserting party: the AWS account the organization is bound to.

            - `type: optional "aws"`

              default: aws

            - `account_id: string`

            - `signed_principal: string`

              The AWS-signed ARN of the IAM principal that requested the token.

          - `Azure object`

            Asserting party: the Azure subscription the organization is bound to.

            - `type: optional "azure"`

              default: azure

            - `subscription_id: string`

          - `Gcp object`

            Asserting party: the GCP project the organization is bound to.

            - `type: optional "gcp"`

              default: gcp

            - `project_number: string`

          - `Oidc object`

            Asserting party: a customer-registered OIDC federation issuer.

            - `type: optional "oidc"`

              default: oidc

            - `issuer: optional string or null`

              The federation issuer's URL. Null when the presented credential failed verification.

        - `ip_address: optional string or null`

        - `subject: optional string or null`

          The provider's verified identifier for the caller; its form depends on the provider.

        - `user_agent: optional string or null`

      - `AttestedDeviceActor object`

        An attested mobile device authenticated via Apple App Attest.

        - `type: optional "attested_device_actor"`

          default: attested_device_actor

        - `external_client_id: string`

        - `kid_hash: string`

        - `ip_address: optional string or null`

        - `user_agent: optional string or null`

    - `id: optional string`

      Unique identifier for the activity e.g. 'activity_abcd1234'

    - `created_at: optional string`

      When this activity occurred.

      format: date-time

    - `organization_id: optional string or null`

      Organization ID this activity is associated with

    - `organization_uuid: optional string or null`

      Organization UUID where the activity occurred. Null when the activity is not tied to an organization (for example, login and logout events or calls to the Compliance API).

  - `GroupMemberAdded object`

    One or more members were added to a group.

    - `type: optional "group_member_added"`

      default: group_member_added

    - `actor: APIActor or UserActor or UnauthenticatedUserActor or 9 more`

      - `APIActor object`

        - `type: optional "api_actor"`

          default: api_actor

        - `api_key_id: string`

        - `ip_address: string`

        - `user_agent: string`

      - `UserActor object`

        - `type: optional "user_actor"`

          default: user_actor

        - `email_address: string`

          format: email

        - `ip_address: string`

        - `user_agent: string`

        - `user_id: string`

      - `UnauthenticatedUserActor object`

        - `type: optional "unauthenticated_user_actor"`

          default: unauthenticated_user_actor

        - `ip_address: string`

        - `user_agent: string`

        - `unauthenticated_email_address: optional string or null`

          format: email

      - `AnthropicActor object`

        - `type: optional "anthropic_actor"`

          default: anthropic_actor

        - `email_address: optional string or null`

          format: email

      - `SystemActor object`

        Automated background processing performed by Anthropic systems, acting
        without a user or customer credential.

        - `type: optional "system_actor"`

          default: system_actor

        - `service: optional string or null`

          Name of the automated process that performed the action, when known.

      - `AgentActor object`

        An agent acting under its own identity rather than a user's.

        - `type: optional "agent_actor"`

          default: agent_actor

        - `agent_id: string`

          The agent's ID, such as "cagt_01HX...".

      - `AdminAPIKeyActor object`

        - `type: optional "admin_api_key_actor"`

          default: admin_api_key_actor

        - `admin_api_key_id: string`

        - `ip_address: string`

        - `user_agent: string`

      - `ServiceAccountActor object`

        - `type: optional "service_account_actor"`

          default: service_account_actor

        - `ip_address: string`

        - `service_account_id: string`

        - `user_agent: string`

      - `ScimDirectorySyncActor object`

        - `type: optional "scim_directory_sync_actor"`

          default: scim_directory_sync_actor

        - `directory_id: string`

        - `workos_event_id: string`

        - `idp_connection_type: optional string or null`

      - `FederatedIdentityActor object`

        A federated external workload authenticated via a verified OIDC token.

        Carries the verified issuer, subject, and audience claims from the
        presented JWT.

        - `type: optional "federated_identity_actor"`

          default: federated_identity_actor

        - `issuer: string`

        - `subject: string`

        - `audience: optional array of string`

        - `ip_address: optional string or null`

        - `user_agent: optional string or null`

      - `FederatedActor object`

        An external identity asserted by a trusted provider — a cloud-provider
        gateway or a customer-registered federation issuer — acting without an
        Anthropic-provisioned account or service account.

        - `type: optional "federated_actor"`

          default: federated_actor

        - `provider: Aws or Azure or Gcp or Oidc`

          - `Aws object`

            Asserting party: the AWS account the organization is bound to.

            - `type: optional "aws"`

              default: aws

            - `account_id: string`

            - `signed_principal: string`

              The AWS-signed ARN of the IAM principal that requested the token.

          - `Azure object`

            Asserting party: the Azure subscription the organization is bound to.

            - `type: optional "azure"`

              default: azure

            - `subscription_id: string`

          - `Gcp object`

            Asserting party: the GCP project the organization is bound to.

            - `type: optional "gcp"`

              default: gcp

            - `project_number: string`

          - `Oidc object`

            Asserting party: a customer-registered OIDC federation issuer.

            - `type: optional "oidc"`

              default: oidc

            - `issuer: optional string or null`

              The federation issuer's URL. Null when the presented credential failed verification.

        - `ip_address: optional string or null`

        - `subject: optional string or null`

          The provider's verified identifier for the caller; its form depends on the provider.

        - `user_agent: optional string or null`

      - `AttestedDeviceActor object`

        An attested mobile device authenticated via Apple App Attest.

        - `type: optional "attested_device_actor"`

          default: attested_device_actor

        - `external_client_id: string`

        - `kid_hash: string`

        - `ip_address: optional string or null`

        - `user_agent: optional string or null`

    - `group_id: string`

      Tagged ID of the group

    - `id: optional string`

      Unique identifier for the activity e.g. 'activity_abcd1234'

    - `created_at: optional string`

      When this activity occurred.

      format: date-time

    - `member_ids: optional array of string`

      Tagged IDs of the members added: user IDs, or service account IDs (svac_...) when a service account was added

    - `organization_id: optional string or null`

      Organization ID this activity is associated with

    - `organization_uuid: optional string or null`

      Organization UUID where the activity occurred. Null when the activity is not tied to an organization (for example, login and logout events or calls to the Compliance API).

  - `GroupMemberAdditionFailed object`

    A request to add members to a group failed. Some of the requested members may have been added before the failure.

    - `type: optional "group_member_addition_failed"`

      default: group_member_addition_failed

    - `actor: APIActor or UserActor or UnauthenticatedUserActor or 9 more`

      - `APIActor object`

        - `type: optional "api_actor"`

          default: api_actor

        - `api_key_id: string`

        - `ip_address: string`

        - `user_agent: string`

      - `UserActor object`

        - `type: optional "user_actor"`

          default: user_actor

        - `email_address: string`

          format: email

        - `ip_address: string`

        - `user_agent: string`

        - `user_id: string`

      - `UnauthenticatedUserActor object`

        - `type: optional "unauthenticated_user_actor"`

          default: unauthenticated_user_actor

        - `ip_address: string`

        - `user_agent: string`

        - `unauthenticated_email_address: optional string or null`

          format: email

      - `AnthropicActor object`

        - `type: optional "anthropic_actor"`

          default: anthropic_actor

        - `email_address: optional string or null`

          format: email

      - `SystemActor object`

        Automated background processing performed by Anthropic systems, acting
        without a user or customer credential.

        - `type: optional "system_actor"`

          default: system_actor

        - `service: optional string or null`

          Name of the automated process that performed the action, when known.

      - `AgentActor object`

        An agent acting under its own identity rather than a user's.

        - `type: optional "agent_actor"`

          default: agent_actor

        - `agent_id: string`

          The agent's ID, such as "cagt_01HX...".

      - `AdminAPIKeyActor object`

        - `type: optional "admin_api_key_actor"`

          default: admin_api_key_actor

        - `admin_api_key_id: string`

        - `ip_address: string`

        - `user_agent: string`

      - `ServiceAccountActor object`

        - `type: optional "service_account_actor"`

          default: service_account_actor

        - `ip_address: string`

        - `service_account_id: string`

        - `user_agent: string`

      - `ScimDirectorySyncActor object`

        - `type: optional "scim_directory_sync_actor"`

          default: scim_directory_sync_actor

        - `directory_id: string`

        - `workos_event_id: string`

        - `idp_connection_type: optional string or null`

      - `FederatedIdentityActor object`

        A federated external workload authenticated via a verified OIDC token.

        Carries the verified issuer, subject, and audience claims from the
        presented JWT.

        - `type: optional "federated_identity_actor"`

          default: federated_identity_actor

        - `issuer: string`

        - `subject: string`

        - `audience: optional array of string`

        - `ip_address: optional string or null`

        - `user_agent: optional string or null`

      - `FederatedActor object`

        An external identity asserted by a trusted provider — a cloud-provider
        gateway or a customer-registered federation issuer — acting without an
        Anthropic-provisioned account or service account.

        - `type: optional "federated_actor"`

          default: federated_actor

        - `provider: Aws or Azure or Gcp or Oidc`

          - `Aws object`

            Asserting party: the AWS account the organization is bound to.

            - `type: optional "aws"`

              default: aws

            - `account_id: string`

            - `signed_principal: string`

              The AWS-signed ARN of the IAM principal that requested the token.

          - `Azure object`

            Asserting party: the Azure subscription the organization is bound to.

            - `type: optional "azure"`

              default: azure

            - `subscription_id: string`

          - `Gcp object`

            Asserting party: the GCP project the organization is bound to.

            - `type: optional "gcp"`

              default: gcp

            - `project_number: string`

          - `Oidc object`

            Asserting party: a customer-registered OIDC federation issuer.

            - `type: optional "oidc"`

              default: oidc

            - `issuer: optional string or null`

              The federation issuer's URL. Null when the presented credential failed verification.

        - `ip_address: optional string or null`

        - `subject: optional string or null`

          The provider's verified identifier for the caller; its form depends on the provider.

        - `user_agent: optional string or null`

      - `AttestedDeviceActor object`

        An attested mobile device authenticated via Apple App Attest.

        - `type: optional "attested_device_actor"`

          default: attested_device_actor

        - `external_client_id: string`

        - `kid_hash: string`

        - `ip_address: optional string or null`

        - `user_agent: optional string or null`

    - `group_id: string`

      Tagged ID of the group

    - `id: optional string`

      Unique identifier for the activity e.g. 'activity_abcd1234'

    - `created_at: optional string`

      When this activity occurred.

      format: date-time

    - `member_ids: optional array of string`

      Tagged IDs of the members the request attempted to add

    - `organization_id: optional string or null`

      Organization ID this activity is associated with

    - `organization_uuid: optional string or null`

      Organization UUID where the activity occurred. Null when the activity is not tied to an organization (for example, login and logout events or calls to the Compliance API).

  - `GroupMemberListViewed object`

    Admin viewed the members of an RBAC group.

    - `type: optional "group_member_list_viewed"`

      default: group_member_list_viewed

    - `actor: APIActor or UserActor or UnauthenticatedUserActor or 9 more`

      - `APIActor object`

        - `type: optional "api_actor"`

          default: api_actor

        - `api_key_id: string`

        - `ip_address: string`

        - `user_agent: string`

      - `UserActor object`

        - `type: optional "user_actor"`

          default: user_actor

        - `email_address: string`

          format: email

        - `ip_address: string`

        - `user_agent: string`

        - `user_id: string`

      - `UnauthenticatedUserActor object`

        - `type: optional "unauthenticated_user_actor"`

          default: unauthenticated_user_actor

        - `ip_address: string`

        - `user_agent: string`

        - `unauthenticated_email_address: optional string or null`

          format: email

      - `AnthropicActor object`

        - `type: optional "anthropic_actor"`

          default: anthropic_actor

        - `email_address: optional string or null`

          format: email

      - `SystemActor object`

        Automated background processing performed by Anthropic systems, acting
        without a user or customer credential.

        - `type: optional "system_actor"`

          default: system_actor

        - `service: optional string or null`

          Name of the automated process that performed the action, when known.

      - `AgentActor object`

        An agent acting under its own identity rather than a user's.

        - `type: optional "agent_actor"`

          default: agent_actor

        - `agent_id: string`

          The agent's ID, such as "cagt_01HX...".

      - `AdminAPIKeyActor object`

        - `type: optional "admin_api_key_actor"`

          default: admin_api_key_actor

        - `admin_api_key_id: string`

        - `ip_address: string`

        - `user_agent: string`

      - `ServiceAccountActor object`

        - `type: optional "service_account_actor"`

          default: service_account_actor

        - `ip_address: string`

        - `service_account_id: string`

        - `user_agent: string`

      - `ScimDirectorySyncActor object`

        - `type: optional "scim_directory_sync_actor"`

          default: scim_directory_sync_actor

        - `directory_id: string`

        - `workos_event_id: string`

        - `idp_connection_type: optional string or null`

      - `FederatedIdentityActor object`

        A federated external workload authenticated via a verified OIDC token.

        Carries the verified issuer, subject, and audience claims from the
        presented JWT.

        - `type: optional "federated_identity_actor"`

          default: federated_identity_actor

        - `issuer: string`

        - `subject: string`

        - `audience: optional array of string`

        - `ip_address: optional string or null`

        - `user_agent: optional string or null`

      - `FederatedActor object`

        An external identity asserted by a trusted provider — a cloud-provider
        gateway or a customer-registered federation issuer — acting without an
        Anthropic-provisioned account or service account.

        - `type: optional "federated_actor"`

          default: federated_actor

        - `provider: Aws or Azure or Gcp or Oidc`

          - `Aws object`

            Asserting party: the AWS account the organization is bound to.

            - `type: optional "aws"`

              default: aws

            - `account_id: string`

            - `signed_principal: string`

              The AWS-signed ARN of the IAM principal that requested the token.

          - `Azure object`

            Asserting party: the Azure subscription the organization is bound to.

            - `type: optional "azure"`

              default: azure

            - `subscription_id: string`

          - `Gcp object`

            Asserting party: the GCP project the organization is bound to.

            - `type: optional "gcp"`

              default: gcp

            - `project_number: string`

          - `Oidc object`

            Asserting party: a customer-registered OIDC federation issuer.

            - `type: optional "oidc"`

              default: oidc

            - `issuer: optional string or null`

              The federation issuer's URL. Null when the presented credential failed verification.

        - `ip_address: optional string or null`

        - `subject: optional string or null`

          The provider's verified identifier for the caller; its form depends on the provider.

        - `user_agent: optional string or null`

      - `AttestedDeviceActor object`

        An attested mobile device authenticated via Apple App Attest.

        - `type: optional "attested_device_actor"`

          default: attested_device_actor

        - `external_client_id: string`

        - `kid_hash: string`

        - `ip_address: optional string or null`

        - `user_agent: optional string or null`

    - `group_id: string`

      Tagged ID of the group

    - `id: optional string`

      Unique identifier for the activity e.g. 'activity_abcd1234'

    - `created_at: optional string`

      When this activity occurred.

      format: date-time

    - `organization_id: optional string or null`

      Organization ID this activity is associated with

    - `organization_uuid: optional string or null`

      Organization UUID where the activity occurred. Null when the activity is not tied to an organization (for example, login and logout events or calls to the Compliance API).

  - `GroupMemberRemovalFailed object`

    A request to remove members from a group failed. Some of the requested members may have been removed before the failure.

    - `type: optional "group_member_removal_failed"`

      default: group_member_removal_failed

    - `actor: APIActor or UserActor or UnauthenticatedUserActor or 9 more`

      - `APIActor object`

        - `type: optional "api_actor"`

          default: api_actor

        - `api_key_id: string`

        - `ip_address: string`

        - `user_agent: string`

      - `UserActor object`

        - `type: optional "user_actor"`

          default: user_actor

        - `email_address: string`

          format: email

        - `ip_address: string`

        - `user_agent: string`

        - `user_id: string`

      - `UnauthenticatedUserActor object`

        - `type: optional "unauthenticated_user_actor"`

          default: unauthenticated_user_actor

        - `ip_address: string`

        - `user_agent: string`

        - `unauthenticated_email_address: optional string or null`

          format: email

      - `AnthropicActor object`

        - `type: optional "anthropic_actor"`

          default: anthropic_actor

        - `email_address: optional string or null`

          format: email

      - `SystemActor object`

        Automated background processing performed by Anthropic systems, acting
        without a user or customer credential.

        - `type: optional "system_actor"`

          default: system_actor

        - `service: optional string or null`

          Name of the automated process that performed the action, when known.

      - `AgentActor object`

        An agent acting under its own identity rather than a user's.

        - `type: optional "agent_actor"`

          default: agent_actor

        - `agent_id: string`

          The agent's ID, such as "cagt_01HX...".

      - `AdminAPIKeyActor object`

        - `type: optional "admin_api_key_actor"`

          default: admin_api_key_actor

        - `admin_api_key_id: string`

        - `ip_address: string`

        - `user_agent: string`

      - `ServiceAccountActor object`

        - `type: optional "service_account_actor"`

          default: service_account_actor

        - `ip_address: string`

        - `service_account_id: string`

        - `user_agent: string`

      - `ScimDirectorySyncActor object`

        - `type: optional "scim_directory_sync_actor"`

          default: scim_directory_sync_actor

        - `directory_id: string`

        - `workos_event_id: string`

        - `idp_connection_type: optional string or null`

      - `FederatedIdentityActor object`

        A federated external workload authenticated via a verified OIDC token.

        Carries the verified issuer, subject, and audience claims from the
        presented JWT.

        - `type: optional "federated_identity_actor"`

          default: federated_identity_actor

        - `issuer: string`

        - `subject: string`

        - `audience: optional array of string`

        - `ip_address: optional string or null`

        - `user_agent: optional string or null`

      - `FederatedActor object`

        An external identity asserted by a trusted provider — a cloud-provider
        gateway or a customer-registered federation issuer — acting without an
        Anthropic-provisioned account or service account.

        - `type: optional "federated_actor"`

          default: federated_actor

        - `provider: Aws or Azure or Gcp or Oidc`

          - `Aws object`

            Asserting party: the AWS account the organization is bound to.

            - `type: optional "aws"`

              default: aws

            - `account_id: string`

            - `signed_principal: string`

              The AWS-signed ARN of the IAM principal that requested the token.

          - `Azure object`

            Asserting party: the Azure subscription the organization is bound to.

            - `type: optional "azure"`

              default: azure

            - `subscription_id: string`

          - `Gcp object`

            Asserting party: the GCP project the organization is bound to.

            - `type: optional "gcp"`

              default: gcp

            - `project_number: string`

          - `Oidc object`

            Asserting party: a customer-registered OIDC federation issuer.

            - `type: optional "oidc"`

              default: oidc

            - `issuer: optional string or null`

              The federation issuer's URL. Null when the presented credential failed verification.

        - `ip_address: optional string or null`

        - `subject: optional string or null`

          The provider's verified identifier for the caller; its form depends on the provider.

        - `user_agent: optional string or null`

      - `AttestedDeviceActor object`

        An attested mobile device authenticated via Apple App Attest.

        - `type: optional "attested_device_actor"`

          default: attested_device_actor

        - `external_client_id: string`

        - `kid_hash: string`

        - `ip_address: optional string or null`

        - `user_agent: optional string or null`

    - `group_id: string`

      Tagged ID of the group

    - `id: optional string`

      Unique identifier for the activity e.g. 'activity_abcd1234'

    - `created_at: optional string`

      When this activity occurred.

      format: date-time

    - `member_ids: optional array of string`

      Tagged IDs of the members the request attempted to remove. These are always recorded as user IDs, since whether a member was a service account is only established once its removal succeeds

    - `organization_id: optional string or null`

      Organization ID this activity is associated with

    - `organization_uuid: optional string or null`

      Organization UUID where the activity occurred. Null when the activity is not tied to an organization (for example, login and logout events or calls to the Compliance API).

  - `GroupMemberRemoved object`

    One or more members were removed from a group.

    - `type: optional "group_member_removed"`

      default: group_member_removed

    - `actor: APIActor or UserActor or UnauthenticatedUserActor or 9 more`

      - `APIActor object`

        - `type: optional "api_actor"`

          default: api_actor

        - `api_key_id: string`

        - `ip_address: string`

        - `user_agent: string`

      - `UserActor object`

        - `type: optional "user_actor"`

          default: user_actor

        - `email_address: string`

          format: email

        - `ip_address: string`

        - `user_agent: string`

        - `user_id: string`

      - `UnauthenticatedUserActor object`

        - `type: optional "unauthenticated_user_actor"`

          default: unauthenticated_user_actor

        - `ip_address: string`

        - `user_agent: string`

        - `unauthenticated_email_address: optional string or null`

          format: email

      - `AnthropicActor object`

        - `type: optional "anthropic_actor"`

          default: anthropic_actor

        - `email_address: optional string or null`

          format: email

      - `SystemActor object`

        Automated background processing performed by Anthropic systems, acting
        without a user or customer credential.

        - `type: optional "system_actor"`

          default: system_actor

        - `service: optional string or null`

          Name of the automated process that performed the action, when known.

      - `AgentActor object`

        An agent acting under its own identity rather than a user's.

        - `type: optional "agent_actor"`

          default: agent_actor

        - `agent_id: string`

          The agent's ID, such as "cagt_01HX...".

      - `AdminAPIKeyActor object`

        - `type: optional "admin_api_key_actor"`

          default: admin_api_key_actor

        - `admin_api_key_id: string`

        - `ip_address: string`

        - `user_agent: string`

      - `ServiceAccountActor object`

        - `type: optional "service_account_actor"`

          default: service_account_actor

        - `ip_address: string`

        - `service_account_id: string`

        - `user_agent: string`

      - `ScimDirectorySyncActor object`

        - `type: optional "scim_directory_sync_actor"`

          default: scim_directory_sync_actor

        - `directory_id: string`

        - `workos_event_id: string`

        - `idp_connection_type: optional string or null`

      - `FederatedIdentityActor object`

        A federated external workload authenticated via a verified OIDC token.

        Carries the verified issuer, subject, and audience claims from the
        presented JWT.

        - `type: optional "federated_identity_actor"`

          default: federated_identity_actor

        - `issuer: string`

        - `subject: string`

        - `audience: optional array of string`

        - `ip_address: optional string or null`

        - `user_agent: optional string or null`

      - `FederatedActor object`

        An external identity asserted by a trusted provider — a cloud-provider
        gateway or a customer-registered federation issuer — acting without an
        Anthropic-provisioned account or service account.

        - `type: optional "federated_actor"`

          default: federated_actor

        - `provider: Aws or Azure or Gcp or Oidc`

          - `Aws object`

            Asserting party: the AWS account the organization is bound to.

            - `type: optional "aws"`

              default: aws

            - `account_id: string`

            - `signed_principal: string`

              The AWS-signed ARN of the IAM principal that requested the token.

          - `Azure object`

            Asserting party: the Azure subscription the organization is bound to.

            - `type: optional "azure"`

              default: azure

            - `subscription_id: string`

          - `Gcp object`

            Asserting party: the GCP project the organization is bound to.

            - `type: optional "gcp"`

              default: gcp

            - `project_number: string`

          - `Oidc object`

            Asserting party: a customer-registered OIDC federation issuer.

            - `type: optional "oidc"`

              default: oidc

            - `issuer: optional string or null`

              The federation issuer's URL. Null when the presented credential failed verification.

        - `ip_address: optional string or null`

        - `subject: optional string or null`

          The provider's verified identifier for the caller; its form depends on the provider.

        - `user_agent: optional string or null`

      - `AttestedDeviceActor object`

        An attested mobile device authenticated via Apple App Attest.

        - `type: optional "attested_device_actor"`

          default: attested_device_actor

        - `external_client_id: string`

        - `kid_hash: string`

        - `ip_address: optional string or null`

        - `user_agent: optional string or null`

    - `group_id: string`

      Tagged ID of the group

    - `id: optional string`

      Unique identifier for the activity e.g. 'activity_abcd1234'

    - `created_at: optional string`

      When this activity occurred.

      format: date-time

    - `member_ids: optional array of string`

      Tagged IDs of the members removed: user IDs, or service account IDs (svac_...) when a service account was removed. A requested member that was not in the group is listed as a user ID

    - `organization_id: optional string or null`

      Organization ID this activity is associated with

    - `organization_uuid: optional string or null`

      Organization UUID where the activity occurred. Null when the activity is not tied to an organization (for example, login and logout events or calls to the Compliance API).

  - `GroupProjectSharesRevoked object`

    An RBAC group's project shares in one organization were revoked in bulk.

    - `type: optional "group_project_shares_revoked"`

      default: group_project_shares_revoked

    - `actor: APIActor or UserActor or UnauthenticatedUserActor or 9 more`

      - `APIActor object`

        - `type: optional "api_actor"`

          default: api_actor

        - `api_key_id: string`

        - `ip_address: string`

        - `user_agent: string`

      - `UserActor object`

        - `type: optional "user_actor"`

          default: user_actor

        - `email_address: string`

          format: email

        - `ip_address: string`

        - `user_agent: string`

        - `user_id: string`

      - `UnauthenticatedUserActor object`

        - `type: optional "unauthenticated_user_actor"`

          default: unauthenticated_user_actor

        - `ip_address: string`

        - `user_agent: string`

        - `unauthenticated_email_address: optional string or null`

          format: email

      - `AnthropicActor object`

        - `type: optional "anthropic_actor"`

          default: anthropic_actor

        - `email_address: optional string or null`

          format: email

      - `SystemActor object`

        Automated background processing performed by Anthropic systems, acting
        without a user or customer credential.

        - `type: optional "system_actor"`

          default: system_actor

        - `service: optional string or null`

          Name of the automated process that performed the action, when known.

      - `AgentActor object`

        An agent acting under its own identity rather than a user's.

        - `type: optional "agent_actor"`

          default: agent_actor

        - `agent_id: string`

          The agent's ID, such as "cagt_01HX...".

      - `AdminAPIKeyActor object`

        - `type: optional "admin_api_key_actor"`

          default: admin_api_key_actor

        - `admin_api_key_id: string`

        - `ip_address: string`

        - `user_agent: string`

      - `ServiceAccountActor object`

        - `type: optional "service_account_actor"`

          default: service_account_actor

        - `ip_address: string`

        - `service_account_id: string`

        - `user_agent: string`

      - `ScimDirectorySyncActor object`

        - `type: optional "scim_directory_sync_actor"`

          default: scim_directory_sync_actor

        - `directory_id: string`

        - `workos_event_id: string`

        - `idp_connection_type: optional string or null`

      - `FederatedIdentityActor object`

        A federated external workload authenticated via a verified OIDC token.

        Carries the verified issuer, subject, and audience claims from the
        presented JWT.

        - `type: optional "federated_identity_actor"`

          default: federated_identity_actor

        - `issuer: string`

        - `subject: string`

        - `audience: optional array of string`

        - `ip_address: optional string or null`

        - `user_agent: optional string or null`

      - `FederatedActor object`

        An external identity asserted by a trusted provider — a cloud-provider
        gateway or a customer-registered federation issuer — acting without an
        Anthropic-provisioned account or service account.

        - `type: optional "federated_actor"`

          default: federated_actor

        - `provider: Aws or Azure or Gcp or Oidc`

          - `Aws object`

            Asserting party: the AWS account the organization is bound to.

            - `type: optional "aws"`

              default: aws

            - `account_id: string`

            - `signed_principal: string`

              The AWS-signed ARN of the IAM principal that requested the token.

          - `Azure object`

            Asserting party: the Azure subscription the organization is bound to.

            - `type: optional "azure"`

              default: azure

            - `subscription_id: string`

          - `Gcp object`

            Asserting party: the GCP project the organization is bound to.

            - `type: optional "gcp"`

              default: gcp

            - `project_number: string`

          - `Oidc object`

            Asserting party: a customer-registered OIDC federation issuer.

            - `type: optional "oidc"`

              default: oidc

            - `issuer: optional string or null`

              The federation issuer's URL. Null when the presented credential failed verification.

        - `ip_address: optional string or null`

        - `subject: optional string or null`

          The provider's verified identifier for the caller; its form depends on the provider.

        - `user_agent: optional string or null`

      - `AttestedDeviceActor object`

        An attested mobile device authenticated via Apple App Attest.

        - `type: optional "attested_device_actor"`

          default: attested_device_actor

        - `external_client_id: string`

        - `kid_hash: string`

        - `ip_address: optional string or null`

        - `user_agent: optional string or null`

    - `group_id: string`

      Tagged ID of the group whose project shares were revoked.

    - `revoked_count: number`

      Number of distinct projects whose share with this group was revoked.

    - `id: optional string`

      Unique identifier for the activity e.g. 'activity_abcd1234'

    - `claude_project_ids: optional array of string`

      Tagged IDs of the projects whose share with this group was revoked.

    - `created_at: optional string`

      When this activity occurred.

      format: date-time

    - `organization_id: optional string or null`

      Organization ID this activity is associated with

    - `organization_uuid: optional string or null`

      Organization UUID where the activity occurred. Null when the activity is not tied to an organization (for example, login and logout events or calls to the Compliance API).

  - `GroupSkillSharesRevoked object`

    An RBAC group's skill shares in one organization were revoked in bulk.

    - `type: optional "group_skill_shares_revoked"`

      default: group_skill_shares_revoked

    - `actor: APIActor or UserActor or UnauthenticatedUserActor or 9 more`

      - `APIActor object`

        - `type: optional "api_actor"`

          default: api_actor

        - `api_key_id: string`

        - `ip_address: string`

        - `user_agent: string`

      - `UserActor object`

        - `type: optional "user_actor"`

          default: user_actor

        - `email_address: string`

          format: email

        - `ip_address: string`

        - `user_agent: string`

        - `user_id: string`

      - `UnauthenticatedUserActor object`

        - `type: optional "unauthenticated_user_actor"`

          default: unauthenticated_user_actor

        - `ip_address: string`

        - `user_agent: string`

        - `unauthenticated_email_address: optional string or null`

          format: email

      - `AnthropicActor object`

        - `type: optional "anthropic_actor"`

          default: anthropic_actor

        - `email_address: optional string or null`

          format: email

      - `SystemActor object`

        Automated background processing performed by Anthropic systems, acting
        without a user or customer credential.

        - `type: optional "system_actor"`

          default: system_actor

        - `service: optional string or null`

          Name of the automated process that performed the action, when known.

      - `AgentActor object`

        An agent acting under its own identity rather than a user's.

        - `type: optional "agent_actor"`

          default: agent_actor

        - `agent_id: string`

          The agent's ID, such as "cagt_01HX...".

      - `AdminAPIKeyActor object`

        - `type: optional "admin_api_key_actor"`

          default: admin_api_key_actor

        - `admin_api_key_id: string`

        - `ip_address: string`

        - `user_agent: string`

      - `ServiceAccountActor object`

        - `type: optional "service_account_actor"`

          default: service_account_actor

        - `ip_address: string`

        - `service_account_id: string`

        - `user_agent: string`

      - `ScimDirectorySyncActor object`

        - `type: optional "scim_directory_sync_actor"`

          default: scim_directory_sync_actor

        - `directory_id: string`

        - `workos_event_id: string`

        - `idp_connection_type: optional string or null`

      - `FederatedIdentityActor object`

        A federated external workload authenticated via a verified OIDC token.

        Carries the verified issuer, subject, and audience claims from the
        presented JWT.

        - `type: optional "federated_identity_actor"`

          default: federated_identity_actor

        - `issuer: string`

        - `subject: string`

        - `audience: optional array of string`

        - `ip_address: optional string or null`

        - `user_agent: optional string or null`

      - `FederatedActor object`

        An external identity asserted by a trusted provider — a cloud-provider
        gateway or a customer-registered federation issuer — acting without an
        Anthropic-provisioned account or service account.

        - `type: optional "federated_actor"`

          default: federated_actor

        - `provider: Aws or Azure or Gcp or Oidc`

          - `Aws object`

            Asserting party: the AWS account the organization is bound to.

            - `type: optional "aws"`

              default: aws

            - `account_id: string`

            - `signed_principal: string`

              The AWS-signed ARN of the IAM principal that requested the token.

          - `Azure object`

            Asserting party: the Azure subscription the organization is bound to.

            - `type: optional "azure"`

              default: azure

            - `subscription_id: string`

          - `Gcp object`

            Asserting party: the GCP project the organization is bound to.

            - `type: optional "gcp"`

              default: gcp

            - `project_number: string`

          - `Oidc object`

            Asserting party: a customer-registered OIDC federation issuer.

            - `type: optional "oidc"`

              default: oidc

            - `issuer: optional string or null`

              The federation issuer's URL. Null when the presented credential failed verification.

        - `ip_address: optional string or null`

        - `subject: optional string or null`

          The provider's verified identifier for the caller; its form depends on the provider.

        - `user_agent: optional string or null`

      - `AttestedDeviceActor object`

        An attested mobile device authenticated via Apple App Attest.

        - `type: optional "attested_device_actor"`

          default: attested_device_actor

        - `external_client_id: string`

        - `kid_hash: string`

        - `ip_address: optional string or null`

        - `user_agent: optional string or null`

    - `group_id: string`

      Tagged ID of the group whose skill shares were revoked.

    - `revoked_count: number`

      Number of distinct skills and plugins whose share with this group was revoked: the combined size of `skill_ids` and `plugin_ids`.

    - `id: optional string`

      Unique identifier for the activity e.g. 'activity_abcd1234'

    - `created_at: optional string`

      When this activity occurred.

      format: date-time

    - `organization_id: optional string or null`

      Organization ID this activity is associated with

    - `organization_uuid: optional string or null`

      Organization UUID where the activity occurred. Null when the activity is not tied to an organization (for example, login and logout events or calls to the Compliance API).

    - `plugin_ids: optional array of string`

      Tagged IDs of the plugins whose share with this group was revoked.

    - `skill_ids: optional array of string`

      Tagged IDs of the skills whose share with this group was revoked.

  - `GroupUpdated object`

    A group was updated (RBAC admin or SCIM provisioning).

    - `type: optional "group_updated"`

      default: group_updated

    - `actor: APIActor or UserActor or UnauthenticatedUserActor or 9 more`

      - `APIActor object`

        - `type: optional "api_actor"`

          default: api_actor

        - `api_key_id: string`

        - `ip_address: string`

        - `user_agent: string`

      - `UserActor object`

        - `type: optional "user_actor"`

          default: user_actor

        - `email_address: string`

          format: email

        - `ip_address: string`

        - `user_agent: string`

        - `user_id: string`

      - `UnauthenticatedUserActor object`

        - `type: optional "unauthenticated_user_actor"`

          default: unauthenticated_user_actor

        - `ip_address: string`

        - `user_agent: string`

        - `unauthenticated_email_address: optional string or null`

          format: email

      - `AnthropicActor object`

        - `type: optional "anthropic_actor"`

          default: anthropic_actor

        - `email_address: optional string or null`

          format: email

      - `SystemActor object`

        Automated background processing performed by Anthropic systems, acting
        without a user or customer credential.

        - `type: optional "system_actor"`

          default: system_actor

        - `service: optional string or null`

          Name of the automated process that performed the action, when known.

      - `AgentActor object`

        An agent acting under its own identity rather than a user's.

        - `type: optional "agent_actor"`

          default: agent_actor

        - `agent_id: string`

          The agent's ID, such as "cagt_01HX...".

      - `AdminAPIKeyActor object`

        - `type: optional "admin_api_key_actor"`

          default: admin_api_key_actor

        - `admin_api_key_id: string`

        - `ip_address: string`

        - `user_agent: string`

      - `ServiceAccountActor object`

        - `type: optional "service_account_actor"`

          default: service_account_actor

        - `ip_address: string`

        - `service_account_id: string`

        - `user_agent: string`

      - `ScimDirectorySyncActor object`

        - `type: optional "scim_directory_sync_actor"`

          default: scim_directory_sync_actor

        - `directory_id: string`

        - `workos_event_id: string`

        - `idp_connection_type: optional string or null`

      - `FederatedIdentityActor object`

        A federated external workload authenticated via a verified OIDC token.

        Carries the verified issuer, subject, and audience claims from the
        presented JWT.

        - `type: optional "federated_identity_actor"`

          default: federated_identity_actor

        - `issuer: string`

        - `subject: string`

        - `audience: optional array of string`

        - `ip_address: optional string or null`

        - `user_agent: optional string or null`

      - `FederatedActor object`

        An external identity asserted by a trusted provider — a cloud-provider
        gateway or a customer-registered federation issuer — acting without an
        Anthropic-provisioned account or service account.

        - `type: optional "federated_actor"`

          default: federated_actor

        - `provider: Aws or Azure or Gcp or Oidc`

          - `Aws object`

            Asserting party: the AWS account the organization is bound to.

            - `type: optional "aws"`

              default: aws

            - `account_id: string`

            - `signed_principal: string`

              The AWS-signed ARN of the IAM principal that requested the token.

          - `Azure object`

            Asserting party: the Azure subscription the organization is bound to.

            - `type: optional "azure"`

              default: azure

            - `subscription_id: string`

          - `Gcp object`

            Asserting party: the GCP project the organization is bound to.

            - `type: optional "gcp"`

              default: gcp

            - `project_number: string`

          - `Oidc object`

            Asserting party: a customer-registered OIDC federation issuer.

            - `type: optional "oidc"`

              default: oidc

            - `issuer: optional string or null`

              The federation issuer's URL. Null when the presented credential failed verification.

        - `ip_address: optional string or null`

        - `subject: optional string or null`

          The provider's verified identifier for the caller; its form depends on the provider.

        - `user_agent: optional string or null`

      - `AttestedDeviceActor object`

        An attested mobile device authenticated via Apple App Attest.

        - `type: optional "attested_device_actor"`

          default: attested_device_actor

        - `external_client_id: string`

        - `kid_hash: string`

        - `ip_address: optional string or null`

        - `user_agent: optional string or null`

    - `group_id: string`

      Tagged ID of the updated group

    - `id: optional string`

      Unique identifier for the activity e.g. 'activity_abcd1234'

    - `created_at: optional string`

      When this activity occurred.

      format: date-time

    - `organization_id: optional string or null`

      Organization ID this activity is associated with

    - `organization_uuid: optional string or null`

      Organization UUID where the activity occurred. Null when the activity is not tied to an organization (for example, login and logout events or calls to the Compliance API).

  - `GroupViewed object`

    A group was viewed.

    - `type: optional "group_viewed"`

      default: group_viewed

    - `actor: APIActor or UserActor or UnauthenticatedUserActor or 9 more`

      - `APIActor object`

        - `type: optional "api_actor"`

          default: api_actor

        - `api_key_id: string`

        - `ip_address: string`

        - `user_agent: string`

      - `UserActor object`

        - `type: optional "user_actor"`

          default: user_actor

        - `email_address: string`

          format: email

        - `ip_address: string`

        - `user_agent: string`

        - `user_id: string`

      - `UnauthenticatedUserActor object`

        - `type: optional "unauthenticated_user_actor"`

          default: unauthenticated_user_actor

        - `ip_address: string`

        - `user_agent: string`

        - `unauthenticated_email_address: optional string or null`

          format: email

      - `AnthropicActor object`

        - `type: optional "anthropic_actor"`

          default: anthropic_actor

        - `email_address: optional string or null`

          format: email

      - `SystemActor object`

        Automated background processing performed by Anthropic systems, acting
        without a user or customer credential.

        - `type: optional "system_actor"`

          default: system_actor

        - `service: optional string or null`

          Name of the automated process that performed the action, when known.

      - `AgentActor object`

        An agent acting under its own identity rather than a user's.

        - `type: optional "agent_actor"`

          default: agent_actor

        - `agent_id: string`

          The agent's ID, such as "cagt_01HX...".

      - `AdminAPIKeyActor object`

        - `type: optional "admin_api_key_actor"`

          default: admin_api_key_actor

        - `admin_api_key_id: string`

        - `ip_address: string`

        - `user_agent: string`

      - `ServiceAccountActor object`

        - `type: optional "service_account_actor"`

          default: service_account_actor

        - `ip_address: string`

        - `service_account_id: string`

        - `user_agent: string`

      - `ScimDirectorySyncActor object`

        - `type: optional "scim_directory_sync_actor"`

          default: scim_directory_sync_actor

        - `directory_id: string`

        - `workos_event_id: string`

        - `idp_connection_type: optional string or null`

      - `FederatedIdentityActor object`

        A federated external workload authenticated via a verified OIDC token.

        Carries the verified issuer, subject, and audience claims from the
        presented JWT.

        - `type: optional "federated_identity_actor"`

          default: federated_identity_actor

        - `issuer: string`

        - `subject: string`

        - `audience: optional array of string`

        - `ip_address: optional string or null`

        - `user_agent: optional string or null`

      - `FederatedActor object`

        An external identity asserted by a trusted provider — a cloud-provider
        gateway or a customer-registered federation issuer — acting without an
        Anthropic-provisioned account or service account.

        - `type: optional "federated_actor"`

          default: federated_actor

        - `provider: Aws or Azure or Gcp or Oidc`

          - `Aws object`

            Asserting party: the AWS account the organization is bound to.

            - `type: optional "aws"`

              default: aws

            - `account_id: string`

            - `signed_principal: string`

              The AWS-signed ARN of the IAM principal that requested the token.

          - `Azure object`

            Asserting party: the Azure subscription the organization is bound to.

            - `type: optional "azure"`

              default: azure

            - `subscription_id: string`

          - `Gcp object`

            Asserting party: the GCP project the organization is bound to.

            - `type: optional "gcp"`

              default: gcp

            - `project_number: string`

          - `Oidc object`

            Asserting party: a customer-registered OIDC federation issuer.

            - `type: optional "oidc"`

              default: oidc

            - `issuer: optional string or null`

              The federation issuer's URL. Null when the presented credential failed verification.

        - `ip_address: optional string or null`

        - `subject: optional string or null`

          The provider's verified identifier for the caller; its form depends on the provider.

        - `user_agent: optional string or null`

      - `AttestedDeviceActor object`

        An attested mobile device authenticated via Apple App Attest.

        - `type: optional "attested_device_actor"`

          default: attested_device_actor

        - `external_client_id: string`

        - `kid_hash: string`

        - `ip_address: optional string or null`

        - `user_agent: optional string or null`

    - `group_id: string`

      Tagged ID of the viewed group

    - `id: optional string`

      Unique identifier for the activity e.g. 'activity_abcd1234'

    - `created_at: optional string`

      When this activity occurred.

      format: date-time

    - `organization_id: optional string or null`

      Organization ID this activity is associated with

    - `organization_uuid: optional string or null`

      Organization UUID where the activity occurred. Null when the activity is not tied to an organization (for example, login and logout events or calls to the Compliance API).

  - `GroupVisibilityUpdated object`

    An RBAC group's visibility policy was updated.

    - `type: optional "group_visibility_updated"`

      default: group_visibility_updated

    - `actor: APIActor or UserActor or UnauthenticatedUserActor or 9 more`

      - `APIActor object`

        - `type: optional "api_actor"`

          default: api_actor

        - `api_key_id: string`

        - `ip_address: string`

        - `user_agent: string`

      - `UserActor object`

        - `type: optional "user_actor"`

          default: user_actor

        - `email_address: string`

          format: email

        - `ip_address: string`

        - `user_agent: string`

        - `user_id: string`

      - `UnauthenticatedUserActor object`

        - `type: optional "unauthenticated_user_actor"`

          default: unauthenticated_user_actor

        - `ip_address: string`

        - `user_agent: string`

        - `unauthenticated_email_address: optional string or null`

          format: email

      - `AnthropicActor object`

        - `type: optional "anthropic_actor"`

          default: anthropic_actor

        - `email_address: optional string or null`

          format: email

      - `SystemActor object`

        Automated background processing performed by Anthropic systems, acting
        without a user or customer credential.

        - `type: optional "system_actor"`

          default: system_actor

        - `service: optional string or null`

          Name of the automated process that performed the action, when known.

      - `AgentActor object`

        An agent acting under its own identity rather than a user's.

        - `type: optional "agent_actor"`

          default: agent_actor

        - `agent_id: string`

          The agent's ID, such as "cagt_01HX...".

      - `AdminAPIKeyActor object`

        - `type: optional "admin_api_key_actor"`

          default: admin_api_key_actor

        - `admin_api_key_id: string`

        - `ip_address: string`

        - `user_agent: string`

      - `ServiceAccountActor object`

        - `type: optional "service_account_actor"`

          default: service_account_actor

        - `ip_address: string`

        - `service_account_id: string`

        - `user_agent: string`

      - `ScimDirectorySyncActor object`

        - `type: optional "scim_directory_sync_actor"`

          default: scim_directory_sync_actor

        - `directory_id: string`

        - `workos_event_id: string`

        - `idp_connection_type: optional string or null`

      - `FederatedIdentityActor object`

        A federated external workload authenticated via a verified OIDC token.

        Carries the verified issuer, subject, and audience claims from the
        presented JWT.

        - `type: optional "federated_identity_actor"`

          default: federated_identity_actor

        - `issuer: string`

        - `subject: string`

        - `audience: optional array of string`

        - `ip_address: optional string or null`

        - `user_agent: optional string or null`

      - `FederatedActor object`

        An external identity asserted by a trusted provider — a cloud-provider
        gateway or a customer-registered federation issuer — acting without an
        Anthropic-provisioned account or service account.

        - `type: optional "federated_actor"`

          default: federated_actor

        - `provider: Aws or Azure or Gcp or Oidc`

          - `Aws object`

            Asserting party: the AWS account the organization is bound to.

            - `type: optional "aws"`

              default: aws

            - `account_id: string`

            - `signed_principal: string`

              The AWS-signed ARN of the IAM principal that requested the token.

          - `Azure object`

            Asserting party: the Azure subscription the organization is bound to.

            - `type: optional "azure"`

              default: azure

            - `subscription_id: string`

          - `Gcp object`

            Asserting party: the GCP project the organization is bound to.

            - `type: optional "gcp"`

              default: gcp

            - `project_number: string`

          - `Oidc object`

            Asserting party: a customer-registered OIDC federation issuer.

            - `type: optional "oidc"`

              default: oidc

            - `issuer: optional string or null`

              The federation issuer's URL. Null when the presented credential failed verification.

        - `ip_address: optional string or null`

        - `subject: optional string or null`

          The provider's verified identifier for the caller; its form depends on the provider.

        - `user_agent: optional string or null`

      - `AttestedDeviceActor object`

        An attested mobile device authenticated via Apple App Attest.

        - `type: optional "attested_device_actor"`

          default: attested_device_actor

        - `external_client_id: string`

        - `kid_hash: string`

        - `ip_address: optional string or null`

        - `user_agent: optional string or null`

    - `group_id: string`

      Tagged ID of the group whose visibility policy was updated.

    - `id: optional string`

      Unique identifier for the activity e.g. 'activity_abcd1234'

    - `created_at: optional string`

      When this activity occurred.

      format: date-time

    - `organization_id: optional string or null`

      Organization ID this activity is associated with

    - `organization_uuid: optional string or null`

      Organization UUID where the activity occurred. Null when the activity is not tied to an organization (for example, login and logout events or calls to the Compliance API).

    - `policies: optional array of object`

      The group's visibility policy after this update.

      - `audience: "everyone" or "members" or "none" or "unspecified"`

        The audience granted this visibility facet.

        - `"everyone"`

        - `"members"`

        - `"none"`

        - `"unspecified"`

      - `visibility_type: "discover" or "share_with" or "unspecified" or "view_members"`

        The visibility facet this entry grants.

        - `"discover"`

        - `"share_with"`

        - `"unspecified"`

        - `"view_members"`

    - `previous_policies: optional array of object`

      The group's visibility policy before this update.

      - `audience: "everyone" or "members" or "none" or "unspecified"`

        The audience granted this visibility facet.

        - `"everyone"`

        - `"members"`

        - `"none"`

        - `"unspecified"`

      - `visibility_type: "discover" or "share_with" or "unspecified" or "view_members"`

        The visibility facet this entry grants.

        - `"discover"`

        - `"share_with"`

        - `"unspecified"`

        - `"view_members"`

  - `InferenceHooksCircuitBreakerTripped object`

    The organization's Inference hooks circuit breaker tripped automatically: calls to the organization's Inference hooks endpoint crossed a failure threshold, and inspection was suspended to protect live traffic. While tripped, requests are handled according to the organization's failure handling setting — allowed through uninspected (fail open) or rejected (fail closed) — and no per-request Inference hooks activities are recorded. Inspection turns back on by itself once the organization's Inference hooks endpoint returns a valid allow or deny answer to Anthropic's test request again, at least 3 minutes after the trip. An administrator can also end the tripped state by re-enabling Inference hooks inspection. If an administrator saves the Inference hooks settings after the trip (even without changing anything) or generates a new signing secret, inspection no longer turns back on by itself and stays off until an administrator re-enables it.

    - `type: optional "inference_hooks_circuit_breaker_tripped"`

      default: inference_hooks_circuit_breaker_tripped

    - `actor: APIActor or UserActor or UnauthenticatedUserActor or 9 more`

      - `APIActor object`

        - `type: optional "api_actor"`

          default: api_actor

        - `api_key_id: string`

        - `ip_address: string`

        - `user_agent: string`

      - `UserActor object`

        - `type: optional "user_actor"`

          default: user_actor

        - `email_address: string`

          format: email

        - `ip_address: string`

        - `user_agent: string`

        - `user_id: string`

      - `UnauthenticatedUserActor object`

        - `type: optional "unauthenticated_user_actor"`

          default: unauthenticated_user_actor

        - `ip_address: string`

        - `user_agent: string`

        - `unauthenticated_email_address: optional string or null`

          format: email

      - `AnthropicActor object`

        - `type: optional "anthropic_actor"`

          default: anthropic_actor

        - `email_address: optional string or null`

          format: email

      - `SystemActor object`

        Automated background processing performed by Anthropic systems, acting
        without a user or customer credential.

        - `type: optional "system_actor"`

          default: system_actor

        - `service: optional string or null`

          Name of the automated process that performed the action, when known.

      - `AgentActor object`

        An agent acting under its own identity rather than a user's.

        - `type: optional "agent_actor"`

          default: agent_actor

        - `agent_id: string`

          The agent's ID, such as "cagt_01HX...".

      - `AdminAPIKeyActor object`

        - `type: optional "admin_api_key_actor"`

          default: admin_api_key_actor

        - `admin_api_key_id: string`

        - `ip_address: string`

        - `user_agent: string`

      - `ServiceAccountActor object`

        - `type: optional "service_account_actor"`

          default: service_account_actor

        - `ip_address: string`

        - `service_account_id: string`

        - `user_agent: string`

      - `ScimDirectorySyncActor object`

        - `type: optional "scim_directory_sync_actor"`

          default: scim_directory_sync_actor

        - `directory_id: string`

        - `workos_event_id: string`

        - `idp_connection_type: optional string or null`

      - `FederatedIdentityActor object`

        A federated external workload authenticated via a verified OIDC token.

        Carries the verified issuer, subject, and audience claims from the
        presented JWT.

        - `type: optional "federated_identity_actor"`

          default: federated_identity_actor

        - `issuer: string`

        - `subject: string`

        - `audience: optional array of string`

        - `ip_address: optional string or null`

        - `user_agent: optional string or null`

      - `FederatedActor object`

        An external identity asserted by a trusted provider — a cloud-provider
        gateway or a customer-registered federation issuer — acting without an
        Anthropic-provisioned account or service account.

        - `type: optional "federated_actor"`

          default: federated_actor

        - `provider: Aws or Azure or Gcp or Oidc`

          - `Aws object`

            Asserting party: the AWS account the organization is bound to.

            - `type: optional "aws"`

              default: aws

            - `account_id: string`

            - `signed_principal: string`

              The AWS-signed ARN of the IAM principal that requested the token.

          - `Azure object`

            Asserting party: the Azure subscription the organization is bound to.

            - `type: optional "azure"`

              default: azure

            - `subscription_id: string`

          - `Gcp object`

            Asserting party: the GCP project the organization is bound to.

            - `type: optional "gcp"`

              default: gcp

            - `project_number: string`

          - `Oidc object`

            Asserting party: a customer-registered OIDC federation issuer.

            - `type: optional "oidc"`

              default: oidc

            - `issuer: optional string or null`

              The federation issuer's URL. Null when the presented credential failed verification.

        - `ip_address: optional string or null`

        - `subject: optional string or null`

          The provider's verified identifier for the caller; its form depends on the provider.

        - `user_agent: optional string or null`

      - `AttestedDeviceActor object`

        An attested mobile device authenticated via Apple App Attest.

        - `type: optional "attested_device_actor"`

          default: attested_device_actor

        - `external_client_id: string`

        - `kid_hash: string`

        - `ip_address: optional string or null`

        - `user_agent: optional string or null`

    - `fail_mode: string`

      The failure handling in effect when the breaker tripped: "fail_open" (requests proceed uninspected) or "fail_closed" (requests are rejected).

    - `trigger_reason: string`

      The kind of failure that crossed the threshold. Currently always "webhook_error": repeated failures of calls to the organization's Inference hooks endpoint.

    - `id: optional string`

      Unique identifier for the activity e.g. 'activity_abcd1234'

    - `created_at: optional string`

      When this activity occurred.

      format: date-time

    - `organization_id: optional string or null`

      Organization ID this activity is associated with

    - `organization_uuid: optional string or null`

      Organization UUID where the activity occurred. Null when the activity is not tied to an organization (for example, login and logout events or calls to the Compliance API).

    - `surface: optional string or null`

      The product surface of the request whose failure tripped the breaker, e.g. "claude-ai" or "claude-code".

  - `InferenceHooksRequestDenied object`

    Inference hooks inspection denied a request. The request was blocked.

    - `type: optional "inference_hooks_request_denied"`

      default: inference_hooks_request_denied

    - `actor: APIActor or UserActor or UnauthenticatedUserActor or 9 more`

      - `APIActor object`

        - `type: optional "api_actor"`

          default: api_actor

        - `api_key_id: string`

        - `ip_address: string`

        - `user_agent: string`

      - `UserActor object`

        - `type: optional "user_actor"`

          default: user_actor

        - `email_address: string`

          format: email

        - `ip_address: string`

        - `user_agent: string`

        - `user_id: string`

      - `UnauthenticatedUserActor object`

        - `type: optional "unauthenticated_user_actor"`

          default: unauthenticated_user_actor

        - `ip_address: string`

        - `user_agent: string`

        - `unauthenticated_email_address: optional string or null`

          format: email

      - `AnthropicActor object`

        - `type: optional "anthropic_actor"`

          default: anthropic_actor

        - `email_address: optional string or null`

          format: email

      - `SystemActor object`

        Automated background processing performed by Anthropic systems, acting
        without a user or customer credential.

        - `type: optional "system_actor"`

          default: system_actor

        - `service: optional string or null`

          Name of the automated process that performed the action, when known.

      - `AgentActor object`

        An agent acting under its own identity rather than a user's.

        - `type: optional "agent_actor"`

          default: agent_actor

        - `agent_id: string`

          The agent's ID, such as "cagt_01HX...".

      - `AdminAPIKeyActor object`

        - `type: optional "admin_api_key_actor"`

          default: admin_api_key_actor

        - `admin_api_key_id: string`

        - `ip_address: string`

        - `user_agent: string`

      - `ServiceAccountActor object`

        - `type: optional "service_account_actor"`

          default: service_account_actor

        - `ip_address: string`

        - `service_account_id: string`

        - `user_agent: string`

      - `ScimDirectorySyncActor object`

        - `type: optional "scim_directory_sync_actor"`

          default: scim_directory_sync_actor

        - `directory_id: string`

        - `workos_event_id: string`

        - `idp_connection_type: optional string or null`

      - `FederatedIdentityActor object`

        A federated external workload authenticated via a verified OIDC token.

        Carries the verified issuer, subject, and audience claims from the
        presented JWT.

        - `type: optional "federated_identity_actor"`

          default: federated_identity_actor

        - `issuer: string`

        - `subject: string`

        - `audience: optional array of string`

        - `ip_address: optional string or null`

        - `user_agent: optional string or null`

      - `FederatedActor object`

        An external identity asserted by a trusted provider — a cloud-provider
        gateway or a customer-registered federation issuer — acting without an
        Anthropic-provisioned account or service account.

        - `type: optional "federated_actor"`

          default: federated_actor

        - `provider: Aws or Azure or Gcp or Oidc`

          - `Aws object`

            Asserting party: the AWS account the organization is bound to.

            - `type: optional "aws"`

              default: aws

            - `account_id: string`

            - `signed_principal: string`

              The AWS-signed ARN of the IAM principal that requested the token.

          - `Azure object`

            Asserting party: the Azure subscription the organization is bound to.

            - `type: optional "azure"`

              default: azure

            - `subscription_id: string`

          - `Gcp object`

            Asserting party: the GCP project the organization is bound to.

            - `type: optional "gcp"`

              default: gcp

            - `project_number: string`

          - `Oidc object`

            Asserting party: a customer-registered OIDC federation issuer.

            - `type: optional "oidc"`

              default: oidc

            - `issuer: optional string or null`

              The federation issuer's URL. Null when the presented credential failed verification.

        - `ip_address: optional string or null`

        - `subject: optional string or null`

          The provider's verified identifier for the caller; its form depends on the provider.

        - `user_agent: optional string or null`

      - `AttestedDeviceActor object`

        An attested mobile device authenticated via Apple App Attest.

        - `type: optional "attested_device_actor"`

          default: attested_device_actor

        - `external_client_id: string`

        - `kid_hash: string`

        - `ip_address: optional string or null`

        - `user_agent: optional string or null`

    - `id: optional string`

      Unique identifier for the activity e.g. 'activity_abcd1234'

    - `conversation_id: optional string or null`

      The conversation the denied request belonged to, when available. The identifier format depends on `surface`.

    - `created_at: optional string`

      When this activity occurred.

      format: date-time

    - `event: optional string or null`

      Which hook event the Inference hooks endpoint denied, the same value it received as `type`: "prompt" (the request's prompt, inspected before the model ran), "tool_call" (the tool calls in a model response, inspected before any of them ran) or "file" (an uploaded file, inspected before it was stored). Absent means "prompt".

    - `organization_id: optional string or null`

      Organization ID this activity is associated with

    - `organization_uuid: optional string or null`

      Organization UUID where the activity occurred. Null when the activity is not tied to an organization (for example, login and logout events or calls to the Compliance API).

    - `reference_id: optional string or null`

      The Inference hooks endpoint's own identifier for this scan, when it returned one — lets this denial be matched to the corresponding record in the inspection provider's console.

    - `request_id: optional string or null`

      Anthropic's identifier for the denied request — the same value sent to the Inference hooks endpoint as `request_id`.

    - `surface: optional string or null`

      The product surface the request came from, e.g. "claude-ai" or "claude-code".

  - `InferenceHooksRequestFailedOpen object`

    A request proceeded without Inference hooks inspection because a verdict could not be obtained and the organization's Inference hooks configuration is set to fail open.

    - `type: optional "inference_hooks_request_failed_open"`

      default: inference_hooks_request_failed_open

    - `actor: APIActor or UserActor or UnauthenticatedUserActor or 9 more`

      - `APIActor object`

        - `type: optional "api_actor"`

          default: api_actor

        - `api_key_id: string`

        - `ip_address: string`

        - `user_agent: string`

      - `UserActor object`

        - `type: optional "user_actor"`

          default: user_actor

        - `email_address: string`

          format: email

        - `ip_address: string`

        - `user_agent: string`

        - `user_id: string`

      - `UnauthenticatedUserActor object`

        - `type: optional "unauthenticated_user_actor"`

          default: unauthenticated_user_actor

        - `ip_address: string`

        - `user_agent: string`

        - `unauthenticated_email_address: optional string or null`

          format: email

      - `AnthropicActor object`

        - `type: optional "anthropic_actor"`

          default: anthropic_actor

        - `email_address: optional string or null`

          format: email

      - `SystemActor object`

        Automated background processing performed by Anthropic systems, acting
        without a user or customer credential.

        - `type: optional "system_actor"`

          default: system_actor

        - `service: optional string or null`

          Name of the automated process that performed the action, when known.

      - `AgentActor object`

        An agent acting under its own identity rather than a user's.

        - `type: optional "agent_actor"`

          default: agent_actor

        - `agent_id: string`

          The agent's ID, such as "cagt_01HX...".

      - `AdminAPIKeyActor object`

        - `type: optional "admin_api_key_actor"`

          default: admin_api_key_actor

        - `admin_api_key_id: string`

        - `ip_address: string`

        - `user_agent: string`

      - `ServiceAccountActor object`

        - `type: optional "service_account_actor"`

          default: service_account_actor

        - `ip_address: string`

        - `service_account_id: string`

        - `user_agent: string`

      - `ScimDirectorySyncActor object`

        - `type: optional "scim_directory_sync_actor"`

          default: scim_directory_sync_actor

        - `directory_id: string`

        - `workos_event_id: string`

        - `idp_connection_type: optional string or null`

      - `FederatedIdentityActor object`

        A federated external workload authenticated via a verified OIDC token.

        Carries the verified issuer, subject, and audience claims from the
        presented JWT.

        - `type: optional "federated_identity_actor"`

          default: federated_identity_actor

        - `issuer: string`

        - `subject: string`

        - `audience: optional array of string`

        - `ip_address: optional string or null`

        - `user_agent: optional string or null`

      - `FederatedActor object`

        An external identity asserted by a trusted provider — a cloud-provider
        gateway or a customer-registered federation issuer — acting without an
        Anthropic-provisioned account or service account.

        - `type: optional "federated_actor"`

          default: federated_actor

        - `provider: Aws or Azure or Gcp or Oidc`

          - `Aws object`

            Asserting party: the AWS account the organization is bound to.

            - `type: optional "aws"`

              default: aws

            - `account_id: string`

            - `signed_principal: string`

              The AWS-signed ARN of the IAM principal that requested the token.

          - `Azure object`

            Asserting party: the Azure subscription the organization is bound to.

            - `type: optional "azure"`

              default: azure

            - `subscription_id: string`

          - `Gcp object`

            Asserting party: the GCP project the organization is bound to.

            - `type: optional "gcp"`

              default: gcp

            - `project_number: string`

          - `Oidc object`

            Asserting party: a customer-registered OIDC federation issuer.

            - `type: optional "oidc"`

              default: oidc

            - `issuer: optional string or null`

              The federation issuer's URL. Null when the presented credential failed verification.

        - `ip_address: optional string or null`

        - `subject: optional string or null`

          The provider's verified identifier for the caller; its form depends on the provider.

        - `user_agent: optional string or null`

      - `AttestedDeviceActor object`

        An attested mobile device authenticated via Apple App Attest.

        - `type: optional "attested_device_actor"`

          default: attested_device_actor

        - `external_client_id: string`

        - `kid_hash: string`

        - `ip_address: optional string or null`

        - `user_agent: optional string or null`

    - `reason: "endpoint_error" or "endpoint_timeout" or "internal_error" or "unspecified"`

      Why Inference hooks inspection did not return a verdict.

      - `"endpoint_error"`

      - `"endpoint_timeout"`

      - `"internal_error"`

      - `"unspecified"`

    - `id: optional string`

      Unique identifier for the activity e.g. 'activity_abcd1234'

    - `conversation_id: optional string or null`

      The conversation the request belonged to, when available. The identifier format depends on `surface`.

    - `created_at: optional string`

      When this activity occurred.

      format: date-time

    - `event: optional string or null`

      Set to "file" for an uploaded file that went ahead without a verdict, the value a call to the Inference hooks endpoint carries as `type` for a file. Absent means the request's prompt or its tool calls.

    - `organization_id: optional string or null`

      Organization ID this activity is associated with

    - `organization_uuid: optional string or null`

      Organization UUID where the activity occurred. Null when the activity is not tied to an organization (for example, login and logout events or calls to the Compliance API).

    - `request_id: optional string or null`

      Anthropic's identifier for the request that proceeded uninspected. When a call to the Inference hooks endpoint was made for this request, it carried this value as `request_id`.

    - `surface: optional string or null`

      The product surface the request came from, e.g. "claude-ai" or "claude-code".

  - `IntegrationUserConnected object`

    User connected to an integration.

    - `type: optional "integration_user_connected"`

      default: integration_user_connected

    - `actor: APIActor or UserActor or UnauthenticatedUserActor or 9 more`

      - `APIActor object`

        - `type: optional "api_actor"`

          default: api_actor

        - `api_key_id: string`

        - `ip_address: string`

        - `user_agent: string`

      - `UserActor object`

        - `type: optional "user_actor"`

          default: user_actor

        - `email_address: string`

          format: email

        - `ip_address: string`

        - `user_agent: string`

        - `user_id: string`

      - `UnauthenticatedUserActor object`

        - `type: optional "unauthenticated_user_actor"`

          default: unauthenticated_user_actor

        - `ip_address: string`

        - `user_agent: string`

        - `unauthenticated_email_address: optional string or null`

          format: email

      - `AnthropicActor object`

        - `type: optional "anthropic_actor"`

          default: anthropic_actor

        - `email_address: optional string or null`

          format: email

      - `SystemActor object`

        Automated background processing performed by Anthropic systems, acting
        without a user or customer credential.

        - `type: optional "system_actor"`

          default: system_actor

        - `service: optional string or null`

          Name of the automated process that performed the action, when known.

      - `AgentActor object`

        An agent acting under its own identity rather than a user's.

        - `type: optional "agent_actor"`

          default: agent_actor

        - `agent_id: string`

          The agent's ID, such as "cagt_01HX...".

      - `AdminAPIKeyActor object`

        - `type: optional "admin_api_key_actor"`

          default: admin_api_key_actor

        - `admin_api_key_id: string`

        - `ip_address: string`

        - `user_agent: string`

      - `ServiceAccountActor object`

        - `type: optional "service_account_actor"`

          default: service_account_actor

        - `ip_address: string`

        - `service_account_id: string`

        - `user_agent: string`

      - `ScimDirectorySyncActor object`

        - `type: optional "scim_directory_sync_actor"`

          default: scim_directory_sync_actor

        - `directory_id: string`

        - `workos_event_id: string`

        - `idp_connection_type: optional string or null`

      - `FederatedIdentityActor object`

        A federated external workload authenticated via a verified OIDC token.

        Carries the verified issuer, subject, and audience claims from the
        presented JWT.

        - `type: optional "federated_identity_actor"`

          default: federated_identity_actor

        - `issuer: string`

        - `subject: string`

        - `audience: optional array of string`

        - `ip_address: optional string or null`

        - `user_agent: optional string or null`

      - `FederatedActor object`

        An external identity asserted by a trusted provider — a cloud-provider
        gateway or a customer-registered federation issuer — acting without an
        Anthropic-provisioned account or service account.

        - `type: optional "federated_actor"`

          default: federated_actor

        - `provider: Aws or Azure or Gcp or Oidc`

          - `Aws object`

            Asserting party: the AWS account the organization is bound to.

            - `type: optional "aws"`

              default: aws

            - `account_id: string`

            - `signed_principal: string`

              The AWS-signed ARN of the IAM principal that requested the token.

          - `Azure object`

            Asserting party: the Azure subscription the organization is bound to.

            - `type: optional "azure"`

              default: azure

            - `subscription_id: string`

          - `Gcp object`

            Asserting party: the GCP project the organization is bound to.

            - `type: optional "gcp"`

              default: gcp

            - `project_number: string`

          - `Oidc object`

            Asserting party: a customer-registered OIDC federation issuer.

            - `type: optional "oidc"`

              default: oidc

            - `issuer: optional string or null`

              The federation issuer's URL. Null when the presented credential failed verification.

        - `ip_address: optional string or null`

        - `subject: optional string or null`

          The provider's verified identifier for the caller; its form depends on the provider.

        - `user_agent: optional string or null`

      - `AttestedDeviceActor object`

        An attested mobile device authenticated via Apple App Attest.

        - `type: optional "attested_device_actor"`

          default: attested_device_actor

        - `external_client_id: string`

        - `kid_hash: string`

        - `ip_address: optional string or null`

        - `user_agent: optional string or null`

    - `id: optional string`

      Unique identifier for the activity e.g. 'activity_abcd1234'

    - `created_at: optional string`

      When this activity occurred.

      format: date-time

    - `integration_type: optional string or null`

      The kind of integration the user connected, e.g. "github", "gdrive", "slack", or "mcp" for a remote MCP server.

    - `mcp_server_id: optional string or null`

      ID of the connected remote MCP server, when the integration is a remote MCP server.

    - `mcp_server_name: optional string or null`

      Display name of the connected remote MCP server, when the integration is a remote MCP server.

    - `organization_id: optional string or null`

      Organization ID this activity is associated with

    - `organization_uuid: optional string or null`

      Organization UUID where the activity occurred. Null when the activity is not tied to an organization (for example, login and logout events or calls to the Compliance API).

    - `token_vault_connect_mode: optional string or null`

      How a token vault credential sign-in was completed: "authorization_server" for a sign-in at an administrator-provided authorization server, or "mcp_server" for a sign-in at a tool server the organization has not registered as a connector.

  - `IntegrationUserDisconnected object`

    User disconnected from an integration.

    - `type: optional "integration_user_disconnected"`

      default: integration_user_disconnected

    - `actor: APIActor or UserActor or UnauthenticatedUserActor or 9 more`

      - `APIActor object`

        - `type: optional "api_actor"`

          default: api_actor

        - `api_key_id: string`

        - `ip_address: string`

        - `user_agent: string`

      - `UserActor object`

        - `type: optional "user_actor"`

          default: user_actor

        - `email_address: string`

          format: email

        - `ip_address: string`

        - `user_agent: string`

        - `user_id: string`

      - `UnauthenticatedUserActor object`

        - `type: optional "unauthenticated_user_actor"`

          default: unauthenticated_user_actor

        - `ip_address: string`

        - `user_agent: string`

        - `unauthenticated_email_address: optional string or null`

          format: email

      - `AnthropicActor object`

        - `type: optional "anthropic_actor"`

          default: anthropic_actor

        - `email_address: optional string or null`

          format: email

      - `SystemActor object`

        Automated background processing performed by Anthropic systems, acting
        without a user or customer credential.

        - `type: optional "system_actor"`

          default: system_actor

        - `service: optional string or null`

          Name of the automated process that performed the action, when known.

      - `AgentActor object`

        An agent acting under its own identity rather than a user's.

        - `type: optional "agent_actor"`

          default: agent_actor

        - `agent_id: string`

          The agent's ID, such as "cagt_01HX...".

      - `AdminAPIKeyActor object`

        - `type: optional "admin_api_key_actor"`

          default: admin_api_key_actor

        - `admin_api_key_id: string`

        - `ip_address: string`

        - `user_agent: string`

      - `ServiceAccountActor object`

        - `type: optional "service_account_actor"`

          default: service_account_actor

        - `ip_address: string`

        - `service_account_id: string`

        - `user_agent: string`

      - `ScimDirectorySyncActor object`

        - `type: optional "scim_directory_sync_actor"`

          default: scim_directory_sync_actor

        - `directory_id: string`

        - `workos_event_id: string`

        - `idp_connection_type: optional string or null`

      - `FederatedIdentityActor object`

        A federated external workload authenticated via a verified OIDC token.

        Carries the verified issuer, subject, and audience claims from the
        presented JWT.

        - `type: optional "federated_identity_actor"`

          default: federated_identity_actor

        - `issuer: string`

        - `subject: string`

        - `audience: optional array of string`

        - `ip_address: optional string or null`

        - `user_agent: optional string or null`

      - `FederatedActor object`

        An external identity asserted by a trusted provider — a cloud-provider
        gateway or a customer-registered federation issuer — acting without an
        Anthropic-provisioned account or service account.

        - `type: optional "federated_actor"`

          default: federated_actor

        - `provider: Aws or Azure or Gcp or Oidc`

          - `Aws object`

            Asserting party: the AWS account the organization is bound to.

            - `type: optional "aws"`

              default: aws

            - `account_id: string`

            - `signed_principal: string`

              The AWS-signed ARN of the IAM principal that requested the token.

          - `Azure object`

            Asserting party: the Azure subscription the organization is bound to.

            - `type: optional "azure"`

              default: azure

            - `subscription_id: string`

          - `Gcp object`

            Asserting party: the GCP project the organization is bound to.

            - `type: optional "gcp"`

              default: gcp

            - `project_number: string`

          - `Oidc object`

            Asserting party: a customer-registered OIDC federation issuer.

            - `type: optional "oidc"`

              default: oidc

            - `issuer: optional string or null`

              The federation issuer's URL. Null when the presented credential failed verification.

        - `ip_address: optional string or null`

        - `subject: optional string or null`

          The provider's verified identifier for the caller; its form depends on the provider.

        - `user_agent: optional string or null`

      - `AttestedDeviceActor object`

        An attested mobile device authenticated via Apple App Attest.

        - `type: optional "attested_device_actor"`

          default: attested_device_actor

        - `external_client_id: string`

        - `kid_hash: string`

        - `ip_address: optional string or null`

        - `user_agent: optional string or null`

    - `id: optional string`

      Unique identifier for the activity e.g. 'activity_abcd1234'

    - `created_at: optional string`

      When this activity occurred.

      format: date-time

    - `integration_type: optional string or null`

      The kind of integration the user disconnected, e.g. "github", "gdrive", "slack", or "mcp" for a remote MCP server.

    - `mcp_server_id: optional string or null`

      ID of the disconnected remote MCP server, when the integration is a remote MCP server.

    - `mcp_server_name: optional string or null`

      Display name of the disconnected remote MCP server, when the integration is a remote MCP server.

    - `organization_id: optional string or null`

      Organization ID this activity is associated with

    - `organization_uuid: optional string or null`

      Organization UUID where the activity occurred. Null when the activity is not tied to an organization (for example, login and logout events or calls to the Compliance API).

  - `InvoiceCollectionMethodUpdated object`

    Invoice collection method was changed.

    - `type: optional "invoice_collection_method_updated"`

      default: invoice_collection_method_updated

    - `actor: APIActor or UserActor or UnauthenticatedUserActor or 9 more`

      - `APIActor object`

        - `type: optional "api_actor"`

          default: api_actor

        - `api_key_id: string`

        - `ip_address: string`

        - `user_agent: string`

      - `UserActor object`

        - `type: optional "user_actor"`

          default: user_actor

        - `email_address: string`

          format: email

        - `ip_address: string`

        - `user_agent: string`

        - `user_id: string`

      - `UnauthenticatedUserActor object`

        - `type: optional "unauthenticated_user_actor"`

          default: unauthenticated_user_actor

        - `ip_address: string`

        - `user_agent: string`

        - `unauthenticated_email_address: optional string or null`

          format: email

      - `AnthropicActor object`

        - `type: optional "anthropic_actor"`

          default: anthropic_actor

        - `email_address: optional string or null`

          format: email

      - `SystemActor object`

        Automated background processing performed by Anthropic systems, acting
        without a user or customer credential.

        - `type: optional "system_actor"`

          default: system_actor

        - `service: optional string or null`

          Name of the automated process that performed the action, when known.

      - `AgentActor object`

        An agent acting under its own identity rather than a user's.

        - `type: optional "agent_actor"`

          default: agent_actor

        - `agent_id: string`

          The agent's ID, such as "cagt_01HX...".

      - `AdminAPIKeyActor object`

        - `type: optional "admin_api_key_actor"`

          default: admin_api_key_actor

        - `admin_api_key_id: string`

        - `ip_address: string`

        - `user_agent: string`

      - `ServiceAccountActor object`

        - `type: optional "service_account_actor"`

          default: service_account_actor

        - `ip_address: string`

        - `service_account_id: string`

        - `user_agent: string`

      - `ScimDirectorySyncActor object`

        - `type: optional "scim_directory_sync_actor"`

          default: scim_directory_sync_actor

        - `directory_id: string`

        - `workos_event_id: string`

        - `idp_connection_type: optional string or null`

      - `FederatedIdentityActor object`

        A federated external workload authenticated via a verified OIDC token.

        Carries the verified issuer, subject, and audience claims from the
        presented JWT.

        - `type: optional "federated_identity_actor"`

          default: federated_identity_actor

        - `issuer: string`

        - `subject: string`

        - `audience: optional array of string`

        - `ip_address: optional string or null`

        - `user_agent: optional string or null`

      - `FederatedActor object`

        An external identity asserted by a trusted provider — a cloud-provider
        gateway or a customer-registered federation issuer — acting without an
        Anthropic-provisioned account or service account.

        - `type: optional "federated_actor"`

          default: federated_actor

        - `provider: Aws or Azure or Gcp or Oidc`

          - `Aws object`

            Asserting party: the AWS account the organization is bound to.

            - `type: optional "aws"`

              default: aws

            - `account_id: string`

            - `signed_principal: string`

              The AWS-signed ARN of the IAM principal that requested the token.

          - `Azure object`

            Asserting party: the Azure subscription the organization is bound to.

            - `type: optional "azure"`

              default: azure

            - `subscription_id: string`

          - `Gcp object`

            Asserting party: the GCP project the organization is bound to.

            - `type: optional "gcp"`

              default: gcp

            - `project_number: string`

          - `Oidc object`

            Asserting party: a customer-registered OIDC federation issuer.

            - `type: optional "oidc"`

              default: oidc

            - `issuer: optional string or null`

              The federation issuer's URL. Null when the presented credential failed verification.

        - `ip_address: optional string or null`

        - `subject: optional string or null`

          The provider's verified identifier for the caller; its form depends on the provider.

        - `user_agent: optional string or null`

      - `AttestedDeviceActor object`

        An attested mobile device authenticated via Apple App Attest.

        - `type: optional "attested_device_actor"`

          default: attested_device_actor

        - `external_client_id: string`

        - `kid_hash: string`

        - `ip_address: optional string or null`

        - `user_agent: optional string or null`

    - `id: optional string`

      Unique identifier for the activity e.g. 'activity_abcd1234'

    - `created_at: optional string`

      When this activity occurred.

      format: date-time

    - `new_collection_method: optional string or null`

      New collection method (e.g. charge_automatically, send_invoice).

    - `organization_id: optional string or null`

      Organization ID this activity is associated with

    - `organization_uuid: optional string or null`

      Organization UUID where the activity occurred. Null when the activity is not tied to an organization (for example, login and logout events or calls to the Compliance API).

  - `UserLoggedOut object`

    A user signed out of one or all sessions.

    - `type: optional "user_logged_out"`

      default: user_logged_out

    - `actor: APIActor or UserActor or UnauthenticatedUserActor or 9 more`

      - `APIActor object`

        - `type: optional "api_actor"`

          default: api_actor

        - `api_key_id: string`

        - `ip_address: string`

        - `user_agent: string`

      - `UserActor object`

        - `type: optional "user_actor"`

          default: user_actor

        - `email_address: string`

          format: email

        - `ip_address: string`

        - `user_agent: string`

        - `user_id: string`

      - `UnauthenticatedUserActor object`

        - `type: optional "unauthenticated_user_actor"`

          default: unauthenticated_user_actor

        - `ip_address: string`

        - `user_agent: string`

        - `unauthenticated_email_address: optional string or null`

          format: email

      - `AnthropicActor object`

        - `type: optional "anthropic_actor"`

          default: anthropic_actor

        - `email_address: optional string or null`

          format: email

      - `SystemActor object`

        Automated background processing performed by Anthropic systems, acting
        without a user or customer credential.

        - `type: optional "system_actor"`

          default: system_actor

        - `service: optional string or null`

          Name of the automated process that performed the action, when known.

      - `AgentActor object`

        An agent acting under its own identity rather than a user's.

        - `type: optional "agent_actor"`

          default: agent_actor

        - `agent_id: string`

          The agent's ID, such as "cagt_01HX...".

      - `AdminAPIKeyActor object`

        - `type: optional "admin_api_key_actor"`

          default: admin_api_key_actor

        - `admin_api_key_id: string`

        - `ip_address: string`

        - `user_agent: string`

      - `ServiceAccountActor object`

        - `type: optional "service_account_actor"`

          default: service_account_actor

        - `ip_address: string`

        - `service_account_id: string`

        - `user_agent: string`

      - `ScimDirectorySyncActor object`

        - `type: optional "scim_directory_sync_actor"`

          default: scim_directory_sync_actor

        - `directory_id: string`

        - `workos_event_id: string`

        - `idp_connection_type: optional string or null`

      - `FederatedIdentityActor object`

        A federated external workload authenticated via a verified OIDC token.

        Carries the verified issuer, subject, and audience claims from the
        presented JWT.

        - `type: optional "federated_identity_actor"`

          default: federated_identity_actor

        - `issuer: string`

        - `subject: string`

        - `audience: optional array of string`

        - `ip_address: optional string or null`

        - `user_agent: optional string or null`

      - `FederatedActor object`

        An external identity asserted by a trusted provider — a cloud-provider
        gateway or a customer-registered federation issuer — acting without an
        Anthropic-provisioned account or service account.

        - `type: optional "federated_actor"`

          default: federated_actor

        - `provider: Aws or Azure or Gcp or Oidc`

          - `Aws object`

            Asserting party: the AWS account the organization is bound to.

            - `type: optional "aws"`

              default: aws

            - `account_id: string`

            - `signed_principal: string`

              The AWS-signed ARN of the IAM principal that requested the token.

          - `Azure object`

            Asserting party: the Azure subscription the organization is bound to.

            - `type: optional "azure"`

              default: azure

            - `subscription_id: string`

          - `Gcp object`

            Asserting party: the GCP project the organization is bound to.

            - `type: optional "gcp"`

              default: gcp

            - `project_number: string`

          - `Oidc object`

            Asserting party: a customer-registered OIDC federation issuer.

            - `type: optional "oidc"`

              default: oidc

            - `issuer: optional string or null`

              The federation issuer's URL. Null when the presented credential failed verification.

        - `ip_address: optional string or null`

        - `subject: optional string or null`

          The provider's verified identifier for the caller; its form depends on the provider.

        - `user_agent: optional string or null`

      - `AttestedDeviceActor object`

        An attested mobile device authenticated via Apple App Attest.

        - `type: optional "attested_device_actor"`

          default: attested_device_actor

        - `external_client_id: string`

        - `kid_hash: string`

        - `ip_address: optional string or null`

        - `user_agent: optional string or null`

    - `id: optional string`

      Unique identifier for the activity e.g. 'activity_abcd1234'

    - `created_at: optional string`

      When this activity occurred.

      format: date-time

    - `organization_id: optional string or null`

      Organization ID this activity is associated with

    - `organization_uuid: optional string or null`

      Organization UUID where the activity occurred. Null when the activity is not tied to an organization (for example, login and logout events or calls to the Compliance API).

  - `LtiLaunchInitiated object`

    LTI launch was initiated.

    - `type: optional "lti_launch_initiated"`

      default: lti_launch_initiated

    - `actor: APIActor or UserActor or UnauthenticatedUserActor or 9 more`

      - `APIActor object`

        - `type: optional "api_actor"`

          default: api_actor

        - `api_key_id: string`

        - `ip_address: string`

        - `user_agent: string`

      - `UserActor object`

        - `type: optional "user_actor"`

          default: user_actor

        - `email_address: string`

          format: email

        - `ip_address: string`

        - `user_agent: string`

        - `user_id: string`

      - `UnauthenticatedUserActor object`

        - `type: optional "unauthenticated_user_actor"`

          default: unauthenticated_user_actor

        - `ip_address: string`

        - `user_agent: string`

        - `unauthenticated_email_address: optional string or null`

          format: email

      - `AnthropicActor object`

        - `type: optional "anthropic_actor"`

          default: anthropic_actor

        - `email_address: optional string or null`

          format: email

      - `SystemActor object`

        Automated background processing performed by Anthropic systems, acting
        without a user or customer credential.

        - `type: optional "system_actor"`

          default: system_actor

        - `service: optional string or null`

          Name of the automated process that performed the action, when known.

      - `AgentActor object`

        An agent acting under its own identity rather than a user's.

        - `type: optional "agent_actor"`

          default: agent_actor

        - `agent_id: string`

          The agent's ID, such as "cagt_01HX...".

      - `AdminAPIKeyActor object`

        - `type: optional "admin_api_key_actor"`

          default: admin_api_key_actor

        - `admin_api_key_id: string`

        - `ip_address: string`

        - `user_agent: string`

      - `ServiceAccountActor object`

        - `type: optional "service_account_actor"`

          default: service_account_actor

        - `ip_address: string`

        - `service_account_id: string`

        - `user_agent: string`

      - `ScimDirectorySyncActor object`

        - `type: optional "scim_directory_sync_actor"`

          default: scim_directory_sync_actor

        - `directory_id: string`

        - `workos_event_id: string`

        - `idp_connection_type: optional string or null`

      - `FederatedIdentityActor object`

        A federated external workload authenticated via a verified OIDC token.

        Carries the verified issuer, subject, and audience claims from the
        presented JWT.

        - `type: optional "federated_identity_actor"`

          default: federated_identity_actor

        - `issuer: string`

        - `subject: string`

        - `audience: optional array of string`

        - `ip_address: optional string or null`

        - `user_agent: optional string or null`

      - `FederatedActor object`

        An external identity asserted by a trusted provider — a cloud-provider
        gateway or a customer-registered federation issuer — acting without an
        Anthropic-provisioned account or service account.

        - `type: optional "federated_actor"`

          default: federated_actor

        - `provider: Aws or Azure or Gcp or Oidc`

          - `Aws object`

            Asserting party: the AWS account the organization is bound to.

            - `type: optional "aws"`

              default: aws

            - `account_id: string`

            - `signed_principal: string`

              The AWS-signed ARN of the IAM principal that requested the token.

          - `Azure object`

            Asserting party: the Azure subscription the organization is bound to.

            - `type: optional "azure"`

              default: azure

            - `subscription_id: string`

          - `Gcp object`

            Asserting party: the GCP project the organization is bound to.

            - `type: optional "gcp"`

              default: gcp

            - `project_number: string`

          - `Oidc object`

            Asserting party: a customer-registered OIDC federation issuer.

            - `type: optional "oidc"`

              default: oidc

            - `issuer: optional string or null`

              The federation issuer's URL. Null when the presented credential failed verification.

        - `ip_address: optional string or null`

        - `subject: optional string or null`

          The provider's verified identifier for the caller; its form depends on the provider.

        - `user_agent: optional string or null`

      - `AttestedDeviceActor object`

        An attested mobile device authenticated via Apple App Attest.

        - `type: optional "attested_device_actor"`

          default: attested_device_actor

        - `external_client_id: string`

        - `kid_hash: string`

        - `ip_address: optional string or null`

        - `user_agent: optional string or null`

    - `id: optional string`

      Unique identifier for the activity e.g. 'activity_abcd1234'

    - `created_at: optional string`

      When this activity occurred.

      format: date-time

    - `organization_id: optional string or null`

      Organization ID this activity is associated with

    - `organization_uuid: optional string or null`

      Organization UUID where the activity occurred. Null when the activity is not tied to an organization (for example, login and logout events or calls to the Compliance API).

  - `LtiLaunchSuccess object`

    LTI launch completed successfully.

    - `type: optional "lti_launch_success"`

      default: lti_launch_success

    - `actor: APIActor or UserActor or UnauthenticatedUserActor or 9 more`

      - `APIActor object`

        - `type: optional "api_actor"`

          default: api_actor

        - `api_key_id: string`

        - `ip_address: string`

        - `user_agent: string`

      - `UserActor object`

        - `type: optional "user_actor"`

          default: user_actor

        - `email_address: string`

          format: email

        - `ip_address: string`

        - `user_agent: string`

        - `user_id: string`

      - `UnauthenticatedUserActor object`

        - `type: optional "unauthenticated_user_actor"`

          default: unauthenticated_user_actor

        - `ip_address: string`

        - `user_agent: string`

        - `unauthenticated_email_address: optional string or null`

          format: email

      - `AnthropicActor object`

        - `type: optional "anthropic_actor"`

          default: anthropic_actor

        - `email_address: optional string or null`

          format: email

      - `SystemActor object`

        Automated background processing performed by Anthropic systems, acting
        without a user or customer credential.

        - `type: optional "system_actor"`

          default: system_actor

        - `service: optional string or null`

          Name of the automated process that performed the action, when known.

      - `AgentActor object`

        An agent acting under its own identity rather than a user's.

        - `type: optional "agent_actor"`

          default: agent_actor

        - `agent_id: string`

          The agent's ID, such as "cagt_01HX...".

      - `AdminAPIKeyActor object`

        - `type: optional "admin_api_key_actor"`

          default: admin_api_key_actor

        - `admin_api_key_id: string`

        - `ip_address: string`

        - `user_agent: string`

      - `ServiceAccountActor object`

        - `type: optional "service_account_actor"`

          default: service_account_actor

        - `ip_address: string`

        - `service_account_id: string`

        - `user_agent: string`

      - `ScimDirectorySyncActor object`

        - `type: optional "scim_directory_sync_actor"`

          default: scim_directory_sync_actor

        - `directory_id: string`

        - `workos_event_id: string`

        - `idp_connection_type: optional string or null`

      - `FederatedIdentityActor object`

        A federated external workload authenticated via a verified OIDC token.

        Carries the verified issuer, subject, and audience claims from the
        presented JWT.

        - `type: optional "federated_identity_actor"`

          default: federated_identity_actor

        - `issuer: string`

        - `subject: string`

        - `audience: optional array of string`

        - `ip_address: optional string or null`

        - `user_agent: optional string or null`

      - `FederatedActor object`

        An external identity asserted by a trusted provider — a cloud-provider
        gateway or a customer-registered federation issuer — acting without an
        Anthropic-provisioned account or service account.

        - `type: optional "federated_actor"`

          default: federated_actor

        - `provider: Aws or Azure or Gcp or Oidc`

          - `Aws object`

            Asserting party: the AWS account the organization is bound to.

            - `type: optional "aws"`

              default: aws

            - `account_id: string`

            - `signed_principal: string`

              The AWS-signed ARN of the IAM principal that requested the token.

          - `Azure object`

            Asserting party: the Azure subscription the organization is bound to.

            - `type: optional "azure"`

              default: azure

            - `subscription_id: string`

          - `Gcp object`

            Asserting party: the GCP project the organization is bound to.

            - `type: optional "gcp"`

              default: gcp

            - `project_number: string`

          - `Oidc object`

            Asserting party: a customer-registered OIDC federation issuer.

            - `type: optional "oidc"`

              default: oidc

            - `issuer: optional string or null`

              The federation issuer's URL. Null when the presented credential failed verification.

        - `ip_address: optional string or null`

        - `subject: optional string or null`

          The provider's verified identifier for the caller; its form depends on the provider.

        - `user_agent: optional string or null`

      - `AttestedDeviceActor object`

        An attested mobile device authenticated via Apple App Attest.

        - `type: optional "attested_device_actor"`

          default: attested_device_actor

        - `external_client_id: string`

        - `kid_hash: string`

        - `ip_address: optional string or null`

        - `user_agent: optional string or null`

    - `id: optional string`

      Unique identifier for the activity e.g. 'activity_abcd1234'

    - `created_at: optional string`

      When this activity occurred.

      format: date-time

    - `organization_id: optional string or null`

      Organization ID this activity is associated with

    - `organization_uuid: optional string or null`

      Organization UUID where the activity occurred. Null when the activity is not tied to an organization (for example, login and logout events or calls to the Compliance API).

  - `LtiPlatformCreated object`

    Anthropic staff created an LTI platform integration on behalf of an org.

    - `type: optional "lti_platform_created"`

      default: lti_platform_created

    - `actor: APIActor or UserActor or UnauthenticatedUserActor or 9 more`

      - `APIActor object`

        - `type: optional "api_actor"`

          default: api_actor

        - `api_key_id: string`

        - `ip_address: string`

        - `user_agent: string`

      - `UserActor object`

        - `type: optional "user_actor"`

          default: user_actor

        - `email_address: string`

          format: email

        - `ip_address: string`

        - `user_agent: string`

        - `user_id: string`

      - `UnauthenticatedUserActor object`

        - `type: optional "unauthenticated_user_actor"`

          default: unauthenticated_user_actor

        - `ip_address: string`

        - `user_agent: string`

        - `unauthenticated_email_address: optional string or null`

          format: email

      - `AnthropicActor object`

        - `type: optional "anthropic_actor"`

          default: anthropic_actor

        - `email_address: optional string or null`

          format: email

      - `SystemActor object`

        Automated background processing performed by Anthropic systems, acting
        without a user or customer credential.

        - `type: optional "system_actor"`

          default: system_actor

        - `service: optional string or null`

          Name of the automated process that performed the action, when known.

      - `AgentActor object`

        An agent acting under its own identity rather than a user's.

        - `type: optional "agent_actor"`

          default: agent_actor

        - `agent_id: string`

          The agent's ID, such as "cagt_01HX...".

      - `AdminAPIKeyActor object`

        - `type: optional "admin_api_key_actor"`

          default: admin_api_key_actor

        - `admin_api_key_id: string`

        - `ip_address: string`

        - `user_agent: string`

      - `ServiceAccountActor object`

        - `type: optional "service_account_actor"`

          default: service_account_actor

        - `ip_address: string`

        - `service_account_id: string`

        - `user_agent: string`

      - `ScimDirectorySyncActor object`

        - `type: optional "scim_directory_sync_actor"`

          default: scim_directory_sync_actor

        - `directory_id: string`

        - `workos_event_id: string`

        - `idp_connection_type: optional string or null`

      - `FederatedIdentityActor object`

        A federated external workload authenticated via a verified OIDC token.

        Carries the verified issuer, subject, and audience claims from the
        presented JWT.

        - `type: optional "federated_identity_actor"`

          default: federated_identity_actor

        - `issuer: string`

        - `subject: string`

        - `audience: optional array of string`

        - `ip_address: optional string or null`

        - `user_agent: optional string or null`

      - `FederatedActor object`

        An external identity asserted by a trusted provider — a cloud-provider
        gateway or a customer-registered federation issuer — acting without an
        Anthropic-provisioned account or service account.

        - `type: optional "federated_actor"`

          default: federated_actor

        - `provider: Aws or Azure or Gcp or Oidc`

          - `Aws object`

            Asserting party: the AWS account the organization is bound to.

            - `type: optional "aws"`

              default: aws

            - `account_id: string`

            - `signed_principal: string`

              The AWS-signed ARN of the IAM principal that requested the token.

          - `Azure object`

            Asserting party: the Azure subscription the organization is bound to.

            - `type: optional "azure"`

              default: azure

            - `subscription_id: string`

          - `Gcp object`

            Asserting party: the GCP project the organization is bound to.

            - `type: optional "gcp"`

              default: gcp

            - `project_number: string`

          - `Oidc object`

            Asserting party: a customer-registered OIDC federation issuer.

            - `type: optional "oidc"`

              default: oidc

            - `issuer: optional string or null`

              The federation issuer's URL. Null when the presented credential failed verification.

        - `ip_address: optional string or null`

        - `subject: optional string or null`

          The provider's verified identifier for the caller; its form depends on the provider.

        - `user_agent: optional string or null`

      - `AttestedDeviceActor object`

        An attested mobile device authenticated via Apple App Attest.

        - `type: optional "attested_device_actor"`

          default: attested_device_actor

        - `external_client_id: string`

        - `kid_hash: string`

        - `ip_address: optional string or null`

        - `user_agent: optional string or null`

    - `lti_platform_id: string`

      UUID of the LTI platform

    - `lti_platform_issuer: string`

      Platform issuer URL

    - `id: optional string`

      Unique identifier for the activity e.g. 'activity_abcd1234'

    - `created_at: optional string`

      When this activity occurred.

      format: date-time

    - `organization_id: optional string or null`

      Organization ID this activity is associated with

    - `organization_uuid: optional string or null`

      Organization UUID where the activity occurred. Null when the activity is not tied to an organization (for example, login and logout events or calls to the Compliance API).

  - `LtiPlatformUpdated object`

    Anthropic staff updated an LTI platform integration on behalf of an org.

    - `type: optional "lti_platform_updated"`

      default: lti_platform_updated

    - `actor: APIActor or UserActor or UnauthenticatedUserActor or 9 more`

      - `APIActor object`

        - `type: optional "api_actor"`

          default: api_actor

        - `api_key_id: string`

        - `ip_address: string`

        - `user_agent: string`

      - `UserActor object`

        - `type: optional "user_actor"`

          default: user_actor

        - `email_address: string`

          format: email

        - `ip_address: string`

        - `user_agent: string`

        - `user_id: string`

      - `UnauthenticatedUserActor object`

        - `type: optional "unauthenticated_user_actor"`

          default: unauthenticated_user_actor

        - `ip_address: string`

        - `user_agent: string`

        - `unauthenticated_email_address: optional string or null`

          format: email

      - `AnthropicActor object`

        - `type: optional "anthropic_actor"`

          default: anthropic_actor

        - `email_address: optional string or null`

          format: email

      - `SystemActor object`

        Automated background processing performed by Anthropic systems, acting
        without a user or customer credential.

        - `type: optional "system_actor"`

          default: system_actor

        - `service: optional string or null`

          Name of the automated process that performed the action, when known.

      - `AgentActor object`

        An agent acting under its own identity rather than a user's.

        - `type: optional "agent_actor"`

          default: agent_actor

        - `agent_id: string`

          The agent's ID, such as "cagt_01HX...".

      - `AdminAPIKeyActor object`

        - `type: optional "admin_api_key_actor"`

          default: admin_api_key_actor

        - `admin_api_key_id: string`

        - `ip_address: string`

        - `user_agent: string`

      - `ServiceAccountActor object`

        - `type: optional "service_account_actor"`

          default: service_account_actor

        - `ip_address: string`

        - `service_account_id: string`

        - `user_agent: string`

      - `ScimDirectorySyncActor object`

        - `type: optional "scim_directory_sync_actor"`

          default: scim_directory_sync_actor

        - `directory_id: string`

        - `workos_event_id: string`

        - `idp_connection_type: optional string or null`

      - `FederatedIdentityActor object`

        A federated external workload authenticated via a verified OIDC token.

        Carries the verified issuer, subject, and audience claims from the
        presented JWT.

        - `type: optional "federated_identity_actor"`

          default: federated_identity_actor

        - `issuer: string`

        - `subject: string`

        - `audience: optional array of string`

        - `ip_address: optional string or null`

        - `user_agent: optional string or null`

      - `FederatedActor object`

        An external identity asserted by a trusted provider — a cloud-provider
        gateway or a customer-registered federation issuer — acting without an
        Anthropic-provisioned account or service account.

        - `type: optional "federated_actor"`

          default: federated_actor

        - `provider: Aws or Azure or Gcp or Oidc`

          - `Aws object`

            Asserting party: the AWS account the organization is bound to.

            - `type: optional "aws"`

              default: aws

            - `account_id: string`

            - `signed_principal: string`

              The AWS-signed ARN of the IAM principal that requested the token.

          - `Azure object`

            Asserting party: the Azure subscription the organization is bound to.

            - `type: optional "azure"`

              default: azure

            - `subscription_id: string`

          - `Gcp object`

            Asserting party: the GCP project the organization is bound to.

            - `type: optional "gcp"`

              default: gcp

            - `project_number: string`

          - `Oidc object`

            Asserting party: a customer-registered OIDC federation issuer.

            - `type: optional "oidc"`

              default: oidc

            - `issuer: optional string or null`

              The federation issuer's URL. Null when the presented credential failed verification.

        - `ip_address: optional string or null`

        - `subject: optional string or null`

          The provider's verified identifier for the caller; its form depends on the provider.

        - `user_agent: optional string or null`

      - `AttestedDeviceActor object`

        An attested mobile device authenticated via Apple App Attest.

        - `type: optional "attested_device_actor"`

          default: attested_device_actor

        - `external_client_id: string`

        - `kid_hash: string`

        - `ip_address: optional string or null`

        - `user_agent: optional string or null`

    - `lti_platform_id: string`

      UUID of the LTI platform

    - `id: optional string`

      Unique identifier for the activity e.g. 'activity_abcd1234'

    - `created_at: optional string`

      When this activity occurred.

      format: date-time

    - `lti_platform_issuer: optional string or null`

      Platform issuer URL

    - `organization_id: optional string or null`

      Organization ID this activity is associated with

    - `organization_uuid: optional string or null`

      Organization UUID where the activity occurred. Null when the activity is not tied to an organization (for example, login and logout events or calls to the Compliance API).

  - `MagicLinkLoginFailed object`

    A magic link sign-in attempt failed.

    - `type: optional "magic_link_login_failed"`

      default: magic_link_login_failed

    - `actor: APIActor or UserActor or UnauthenticatedUserActor or 9 more`

      - `APIActor object`

        - `type: optional "api_actor"`

          default: api_actor

        - `api_key_id: string`

        - `ip_address: string`

        - `user_agent: string`

      - `UserActor object`

        - `type: optional "user_actor"`

          default: user_actor

        - `email_address: string`

          format: email

        - `ip_address: string`

        - `user_agent: string`

        - `user_id: string`

      - `UnauthenticatedUserActor object`

        - `type: optional "unauthenticated_user_actor"`

          default: unauthenticated_user_actor

        - `ip_address: string`

        - `user_agent: string`

        - `unauthenticated_email_address: optional string or null`

          format: email

      - `AnthropicActor object`

        - `type: optional "anthropic_actor"`

          default: anthropic_actor

        - `email_address: optional string or null`

          format: email

      - `SystemActor object`

        Automated background processing performed by Anthropic systems, acting
        without a user or customer credential.

        - `type: optional "system_actor"`

          default: system_actor

        - `service: optional string or null`

          Name of the automated process that performed the action, when known.

      - `AgentActor object`

        An agent acting under its own identity rather than a user's.

        - `type: optional "agent_actor"`

          default: agent_actor

        - `agent_id: string`

          The agent's ID, such as "cagt_01HX...".

      - `AdminAPIKeyActor object`

        - `type: optional "admin_api_key_actor"`

          default: admin_api_key_actor

        - `admin_api_key_id: string`

        - `ip_address: string`

        - `user_agent: string`

      - `ServiceAccountActor object`

        - `type: optional "service_account_actor"`

          default: service_account_actor

        - `ip_address: string`

        - `service_account_id: string`

        - `user_agent: string`

      - `ScimDirectorySyncActor object`

        - `type: optional "scim_directory_sync_actor"`

          default: scim_directory_sync_actor

        - `directory_id: string`

        - `workos_event_id: string`

        - `idp_connection_type: optional string or null`

      - `FederatedIdentityActor object`

        A federated external workload authenticated via a verified OIDC token.

        Carries the verified issuer, subject, and audience claims from the
        presented JWT.

        - `type: optional "federated_identity_actor"`

          default: federated_identity_actor

        - `issuer: string`

        - `subject: string`

        - `audience: optional array of string`

        - `ip_address: optional string or null`

        - `user_agent: optional string or null`

      - `FederatedActor object`

        An external identity asserted by a trusted provider — a cloud-provider
        gateway or a customer-registered federation issuer — acting without an
        Anthropic-provisioned account or service account.

        - `type: optional "federated_actor"`

          default: federated_actor

        - `provider: Aws or Azure or Gcp or Oidc`

          - `Aws object`

            Asserting party: the AWS account the organization is bound to.

            - `type: optional "aws"`

              default: aws

            - `account_id: string`

            - `signed_principal: string`

              The AWS-signed ARN of the IAM principal that requested the token.

          - `Azure object`

            Asserting party: the Azure subscription the organization is bound to.

            - `type: optional "azure"`

              default: azure

            - `subscription_id: string`

          - `Gcp object`

            Asserting party: the GCP project the organization is bound to.

            - `type: optional "gcp"`

              default: gcp

            - `project_number: string`

          - `Oidc object`

            Asserting party: a customer-registered OIDC federation issuer.

            - `type: optional "oidc"`

              default: oidc

            - `issuer: optional string or null`

              The federation issuer's URL. Null when the presented credential failed verification.

        - `ip_address: optional string or null`

        - `subject: optional string or null`

          The provider's verified identifier for the caller; its form depends on the provider.

        - `user_agent: optional string or null`

      - `AttestedDeviceActor object`

        An attested mobile device authenticated via Apple App Attest.

        - `type: optional "attested_device_actor"`

          default: attested_device_actor

        - `external_client_id: string`

        - `kid_hash: string`

        - `ip_address: optional string or null`

        - `user_agent: optional string or null`

    - `id: optional string`

      Unique identifier for the activity e.g. 'activity_abcd1234'

    - `created_at: optional string`

      When this activity occurred.

      format: date-time

    - `organization_id: optional string or null`

      Organization ID this activity is associated with

    - `organization_uuid: optional string or null`

      Organization UUID where the activity occurred. Null when the activity is not tied to an organization (for example, login and logout events or calls to the Compliance API).

  - `MagicLinkLoginInitiated object`

    A user requested a magic link sign-in email.

    - `type: optional "magic_link_login_initiated"`

      default: magic_link_login_initiated

    - `actor: APIActor or UserActor or UnauthenticatedUserActor or 9 more`

      - `APIActor object`

        - `type: optional "api_actor"`

          default: api_actor

        - `api_key_id: string`

        - `ip_address: string`

        - `user_agent: string`

      - `UserActor object`

        - `type: optional "user_actor"`

          default: user_actor

        - `email_address: string`

          format: email

        - `ip_address: string`

        - `user_agent: string`

        - `user_id: string`

      - `UnauthenticatedUserActor object`

        - `type: optional "unauthenticated_user_actor"`

          default: unauthenticated_user_actor

        - `ip_address: string`

        - `user_agent: string`

        - `unauthenticated_email_address: optional string or null`

          format: email

      - `AnthropicActor object`

        - `type: optional "anthropic_actor"`

          default: anthropic_actor

        - `email_address: optional string or null`

          format: email

      - `SystemActor object`

        Automated background processing performed by Anthropic systems, acting
        without a user or customer credential.

        - `type: optional "system_actor"`

          default: system_actor

        - `service: optional string or null`

          Name of the automated process that performed the action, when known.

      - `AgentActor object`

        An agent acting under its own identity rather than a user's.

        - `type: optional "agent_actor"`

          default: agent_actor

        - `agent_id: string`

          The agent's ID, such as "cagt_01HX...".

      - `AdminAPIKeyActor object`

        - `type: optional "admin_api_key_actor"`

          default: admin_api_key_actor

        - `admin_api_key_id: string`

        - `ip_address: string`

        - `user_agent: string`

      - `ServiceAccountActor object`

        - `type: optional "service_account_actor"`

          default: service_account_actor

        - `ip_address: string`

        - `service_account_id: string`

        - `user_agent: string`

      - `ScimDirectorySyncActor object`

        - `type: optional "scim_directory_sync_actor"`

          default: scim_directory_sync_actor

        - `directory_id: string`

        - `workos_event_id: string`

        - `idp_connection_type: optional string or null`

      - `FederatedIdentityActor object`

        A federated external workload authenticated via a verified OIDC token.

        Carries the verified issuer, subject, and audience claims from the
        presented JWT.

        - `type: optional "federated_identity_actor"`

          default: federated_identity_actor

        - `issuer: string`

        - `subject: string`

        - `audience: optional array of string`

        - `ip_address: optional string or null`

        - `user_agent: optional string or null`

      - `FederatedActor object`

        An external identity asserted by a trusted provider — a cloud-provider
        gateway or a customer-registered federation issuer — acting without an
        Anthropic-provisioned account or service account.

        - `type: optional "federated_actor"`

          default: federated_actor

        - `provider: Aws or Azure or Gcp or Oidc`

          - `Aws object`

            Asserting party: the AWS account the organization is bound to.

            - `type: optional "aws"`

              default: aws

            - `account_id: string`

            - `signed_principal: string`

              The AWS-signed ARN of the IAM principal that requested the token.

          - `Azure object`

            Asserting party: the Azure subscription the organization is bound to.

            - `type: optional "azure"`

              default: azure

            - `subscription_id: string`

          - `Gcp object`

            Asserting party: the GCP project the organization is bound to.

            - `type: optional "gcp"`

              default: gcp

            - `project_number: string`

          - `Oidc object`

            Asserting party: a customer-registered OIDC federation issuer.

            - `type: optional "oidc"`

              default: oidc

            - `issuer: optional string or null`

              The federation issuer's URL. Null when the presented credential failed verification.

        - `ip_address: optional string or null`

        - `subject: optional string or null`

          The provider's verified identifier for the caller; its form depends on the provider.

        - `user_agent: optional string or null`

      - `AttestedDeviceActor object`

        An attested mobile device authenticated via Apple App Attest.

        - `type: optional "attested_device_actor"`

          default: attested_device_actor

        - `external_client_id: string`

        - `kid_hash: string`

        - `ip_address: optional string or null`

        - `user_agent: optional string or null`

    - `id: optional string`

      Unique identifier for the activity e.g. 'activity_abcd1234'

    - `created_at: optional string`

      When this activity occurred.

      format: date-time

    - `organization_id: optional string or null`

      Organization ID this activity is associated with

    - `organization_uuid: optional string or null`

      Organization UUID where the activity occurred. Null when the activity is not tied to an organization (for example, login and logout events or calls to the Compliance API).

  - `MagicLinkLoginSucceeded object`

    A user successfully signed in with a magic link email.

    - `type: optional "magic_link_login_succeeded"`

      default: magic_link_login_succeeded

    - `actor: APIActor or UserActor or UnauthenticatedUserActor or 9 more`

      - `APIActor object`

        - `type: optional "api_actor"`

          default: api_actor

        - `api_key_id: string`

        - `ip_address: string`

        - `user_agent: string`

      - `UserActor object`

        - `type: optional "user_actor"`

          default: user_actor

        - `email_address: string`

          format: email

        - `ip_address: string`

        - `user_agent: string`

        - `user_id: string`

      - `UnauthenticatedUserActor object`

        - `type: optional "unauthenticated_user_actor"`

          default: unauthenticated_user_actor

        - `ip_address: string`

        - `user_agent: string`

        - `unauthenticated_email_address: optional string or null`

          format: email

      - `AnthropicActor object`

        - `type: optional "anthropic_actor"`

          default: anthropic_actor

        - `email_address: optional string or null`

          format: email

      - `SystemActor object`

        Automated background processing performed by Anthropic systems, acting
        without a user or customer credential.

        - `type: optional "system_actor"`

          default: system_actor

        - `service: optional string or null`

          Name of the automated process that performed the action, when known.

      - `AgentActor object`

        An agent acting under its own identity rather than a user's.

        - `type: optional "agent_actor"`

          default: agent_actor

        - `agent_id: string`

          The agent's ID, such as "cagt_01HX...".

      - `AdminAPIKeyActor object`

        - `type: optional "admin_api_key_actor"`

          default: admin_api_key_actor

        - `admin_api_key_id: string`

        - `ip_address: string`

        - `user_agent: string`

      - `ServiceAccountActor object`

        - `type: optional "service_account_actor"`

          default: service_account_actor

        - `ip_address: string`

        - `service_account_id: string`

        - `user_agent: string`

      - `ScimDirectorySyncActor object`

        - `type: optional "scim_directory_sync_actor"`

          default: scim_directory_sync_actor

        - `directory_id: string`

        - `workos_event_id: string`

        - `idp_connection_type: optional string or null`

      - `FederatedIdentityActor object`

        A federated external workload authenticated via a verified OIDC token.

        Carries the verified issuer, subject, and audience claims from the
        presented JWT.

        - `type: optional "federated_identity_actor"`

          default: federated_identity_actor

        - `issuer: string`

        - `subject: string`

        - `audience: optional array of string`

        - `ip_address: optional string or null`

        - `user_agent: optional string or null`

      - `FederatedActor object`

        An external identity asserted by a trusted provider — a cloud-provider
        gateway or a customer-registered federation issuer — acting without an
        Anthropic-provisioned account or service account.

        - `type: optional "federated_actor"`

          default: federated_actor

        - `provider: Aws or Azure or Gcp or Oidc`

          - `Aws object`

            Asserting party: the AWS account the organization is bound to.

            - `type: optional "aws"`

              default: aws

            - `account_id: string`

            - `signed_principal: string`

              The AWS-signed ARN of the IAM principal that requested the token.

          - `Azure object`

            Asserting party: the Azure subscription the organization is bound to.

            - `type: optional "azure"`

              default: azure

            - `subscription_id: string`

          - `Gcp object`

            Asserting party: the GCP project the organization is bound to.

            - `type: optional "gcp"`

              default: gcp

            - `project_number: string`

          - `Oidc object`

            Asserting party: a customer-registered OIDC federation issuer.

            - `type: optional "oidc"`

              default: oidc

            - `issuer: optional string or null`

              The federation issuer's URL. Null when the presented credential failed verification.

        - `ip_address: optional string or null`

        - `subject: optional string or null`

          The provider's verified identifier for the caller; its form depends on the provider.

        - `user_agent: optional string or null`

      - `AttestedDeviceActor object`

        An attested mobile device authenticated via Apple App Attest.

        - `type: optional "attested_device_actor"`

          default: attested_device_actor

        - `external_client_id: string`

        - `kid_hash: string`

        - `ip_address: optional string or null`

        - `user_agent: optional string or null`

    - `id: optional string`

      Unique identifier for the activity e.g. 'activity_abcd1234'

    - `auth_method: optional "magic_link" or "unspecified" or null`

      The method the user used to authenticate. May be absent on activities recorded before this field was introduced.

      - `"magic_link"`

      - `"unspecified"`

    - `created_at: optional string`

      When this activity occurred.

      format: date-time

    - `mfa_method: optional "not_used" or "unspecified" or null`

      The second authentication factor performed during this login, if any. `null` when the second-factor status is not recorded on this event — for example, when authentication was delegated to an external identity provider and any second factor is not visible to Anthropic, or when this event is one step of a multistep login whose MFA is reported on another activity. May be absent on activities recorded before this field was introduced.

      - `"not_used"`

      - `"unspecified"`

    - `organization_id: optional string or null`

      Organization ID this activity is associated with

    - `organization_uuid: optional string or null`

      Organization UUID where the activity occurred. Null when the activity is not tied to an organization (for example, login and logout events or calls to the Compliance API).

  - `ManagedOrganizationSetupCompleted object`

    Managed (AWS Marketplace) organization setup was completed.

    - `type: optional "managed_organization_setup_completed"`

      default: managed_organization_setup_completed

    - `actor: APIActor or UserActor or UnauthenticatedUserActor or 9 more`

      - `APIActor object`

        - `type: optional "api_actor"`

          default: api_actor

        - `api_key_id: string`

        - `ip_address: string`

        - `user_agent: string`

      - `UserActor object`

        - `type: optional "user_actor"`

          default: user_actor

        - `email_address: string`

          format: email

        - `ip_address: string`

        - `user_agent: string`

        - `user_id: string`

      - `UnauthenticatedUserActor object`

        - `type: optional "unauthenticated_user_actor"`

          default: unauthenticated_user_actor

        - `ip_address: string`

        - `user_agent: string`

        - `unauthenticated_email_address: optional string or null`

          format: email

      - `AnthropicActor object`

        - `type: optional "anthropic_actor"`

          default: anthropic_actor

        - `email_address: optional string or null`

          format: email

      - `SystemActor object`

        Automated background processing performed by Anthropic systems, acting
        without a user or customer credential.

        - `type: optional "system_actor"`

          default: system_actor

        - `service: optional string or null`

          Name of the automated process that performed the action, when known.

      - `AgentActor object`

        An agent acting under its own identity rather than a user's.

        - `type: optional "agent_actor"`

          default: agent_actor

        - `agent_id: string`

          The agent's ID, such as "cagt_01HX...".

      - `AdminAPIKeyActor object`

        - `type: optional "admin_api_key_actor"`

          default: admin_api_key_actor

        - `admin_api_key_id: string`

        - `ip_address: string`

        - `user_agent: string`

      - `ServiceAccountActor object`

        - `type: optional "service_account_actor"`

          default: service_account_actor

        - `ip_address: string`

        - `service_account_id: string`

        - `user_agent: string`

      - `ScimDirectorySyncActor object`

        - `type: optional "scim_directory_sync_actor"`

          default: scim_directory_sync_actor

        - `directory_id: string`

        - `workos_event_id: string`

        - `idp_connection_type: optional string or null`

      - `FederatedIdentityActor object`

        A federated external workload authenticated via a verified OIDC token.

        Carries the verified issuer, subject, and audience claims from the
        presented JWT.

        - `type: optional "federated_identity_actor"`

          default: federated_identity_actor

        - `issuer: string`

        - `subject: string`

        - `audience: optional array of string`

        - `ip_address: optional string or null`

        - `user_agent: optional string or null`

      - `FederatedActor object`

        An external identity asserted by a trusted provider — a cloud-provider
        gateway or a customer-registered federation issuer — acting without an
        Anthropic-provisioned account or service account.

        - `type: optional "federated_actor"`

          default: federated_actor

        - `provider: Aws or Azure or Gcp or Oidc`

          - `Aws object`

            Asserting party: the AWS account the organization is bound to.

            - `type: optional "aws"`

              default: aws

            - `account_id: string`

            - `signed_principal: string`

              The AWS-signed ARN of the IAM principal that requested the token.

          - `Azure object`

            Asserting party: the Azure subscription the organization is bound to.

            - `type: optional "azure"`

              default: azure

            - `subscription_id: string`

          - `Gcp object`

            Asserting party: the GCP project the organization is bound to.

            - `type: optional "gcp"`

              default: gcp

            - `project_number: string`

          - `Oidc object`

            Asserting party: a customer-registered OIDC federation issuer.

            - `type: optional "oidc"`

              default: oidc

            - `issuer: optional string or null`

              The federation issuer's URL. Null when the presented credential failed verification.

        - `ip_address: optional string or null`

        - `subject: optional string or null`

          The provider's verified identifier for the caller; its form depends on the provider.

        - `user_agent: optional string or null`

      - `AttestedDeviceActor object`

        An attested mobile device authenticated via Apple App Attest.

        - `type: optional "attested_device_actor"`

          default: attested_device_actor

        - `external_client_id: string`

        - `kid_hash: string`

        - `ip_address: optional string or null`

        - `user_agent: optional string or null`

    - `id: optional string`

      Unique identifier for the activity e.g. 'activity_abcd1234'

    - `created_at: optional string`

      When this activity occurred.

      format: date-time

    - `organization_id: optional string or null`

      Organization ID this activity is associated with

    - `organization_uuid: optional string or null`

      Organization UUID where the activity occurred. Null when the activity is not tied to an organization (for example, login and logout events or calls to the Compliance API).

  - `MarketplaceCreated object`

    Admin created an organization marketplace.

    - `type: optional "marketplace_created"`

      default: marketplace_created

    - `actor: APIActor or UserActor or UnauthenticatedUserActor or 9 more`

      - `APIActor object`

        - `type: optional "api_actor"`

          default: api_actor

        - `api_key_id: string`

        - `ip_address: string`

        - `user_agent: string`

      - `UserActor object`

        - `type: optional "user_actor"`

          default: user_actor

        - `email_address: string`

          format: email

        - `ip_address: string`

        - `user_agent: string`

        - `user_id: string`

      - `UnauthenticatedUserActor object`

        - `type: optional "unauthenticated_user_actor"`

          default: unauthenticated_user_actor

        - `ip_address: string`

        - `user_agent: string`

        - `unauthenticated_email_address: optional string or null`

          format: email

      - `AnthropicActor object`

        - `type: optional "anthropic_actor"`

          default: anthropic_actor

        - `email_address: optional string or null`

          format: email

      - `SystemActor object`

        Automated background processing performed by Anthropic systems, acting
        without a user or customer credential.

        - `type: optional "system_actor"`

          default: system_actor

        - `service: optional string or null`

          Name of the automated process that performed the action, when known.

      - `AgentActor object`

        An agent acting under its own identity rather than a user's.

        - `type: optional "agent_actor"`

          default: agent_actor

        - `agent_id: string`

          The agent's ID, such as "cagt_01HX...".

      - `AdminAPIKeyActor object`

        - `type: optional "admin_api_key_actor"`

          default: admin_api_key_actor

        - `admin_api_key_id: string`

        - `ip_address: string`

        - `user_agent: string`

      - `ServiceAccountActor object`

        - `type: optional "service_account_actor"`

          default: service_account_actor

        - `ip_address: string`

        - `service_account_id: string`

        - `user_agent: string`

      - `ScimDirectorySyncActor object`

        - `type: optional "scim_directory_sync_actor"`

          default: scim_directory_sync_actor

        - `directory_id: string`

        - `workos_event_id: string`

        - `idp_connection_type: optional string or null`

      - `FederatedIdentityActor object`

        A federated external workload authenticated via a verified OIDC token.

        Carries the verified issuer, subject, and audience claims from the
        presented JWT.

        - `type: optional "federated_identity_actor"`

          default: federated_identity_actor

        - `issuer: string`

        - `subject: string`

        - `audience: optional array of string`

        - `ip_address: optional string or null`

        - `user_agent: optional string or null`

      - `FederatedActor object`

        An external identity asserted by a trusted provider — a cloud-provider
        gateway or a customer-registered federation issuer — acting without an
        Anthropic-provisioned account or service account.

        - `type: optional "federated_actor"`

          default: federated_actor

        - `provider: Aws or Azure or Gcp or Oidc`

          - `Aws object`

            Asserting party: the AWS account the organization is bound to.

            - `type: optional "aws"`

              default: aws

            - `account_id: string`

            - `signed_principal: string`

              The AWS-signed ARN of the IAM principal that requested the token.

          - `Azure object`

            Asserting party: the Azure subscription the organization is bound to.

            - `type: optional "azure"`

              default: azure

            - `subscription_id: string`

          - `Gcp object`

            Asserting party: the GCP project the organization is bound to.

            - `type: optional "gcp"`

              default: gcp

            - `project_number: string`

          - `Oidc object`

            Asserting party: a customer-registered OIDC federation issuer.

            - `type: optional "oidc"`

              default: oidc

            - `issuer: optional string or null`

              The federation issuer's URL. Null when the presented credential failed verification.

        - `ip_address: optional string or null`

        - `subject: optional string or null`

          The provider's verified identifier for the caller; its form depends on the provider.

        - `user_agent: optional string or null`

      - `AttestedDeviceActor object`

        An attested mobile device authenticated via Apple App Attest.

        - `type: optional "attested_device_actor"`

          default: attested_device_actor

        - `external_client_id: string`

        - `kid_hash: string`

        - `ip_address: optional string or null`

        - `user_agent: optional string or null`

    - `marketplace_id: string`

      Tagged ID of the marketplace

    - `id: optional string`

      Unique identifier for the activity e.g. 'activity_abcd1234'

    - `attestations: optional array of object`

      Legal attestations given with this change, such as "safe_for_phi"; empty when the request carried none.

      - `type: string`

        Attestation type, such as "safe_for_phi" (acceptance of the HIPAA notice shown for the change).

      - `content_hash: string`

        Digest of the legal text that was accepted, identifying its version, as the actor's client reported it (not verified against a known document).

    - `created_at: optional string`

      When this activity occurred.

      format: date-time

    - `default_installation_preference: optional string or null`

      Default installation preference the marketplace was created with, applied to its plugins that have no preference of their own (required, auto_install, available or not_available); absent when none was set

    - `organization_id: optional string or null`

      Organization ID this activity is associated with

    - `organization_uuid: optional string or null`

      Organization UUID where the activity occurred. Null when the activity is not tied to an organization (for example, login and logout events or calls to the Compliance API).

  - `MarketplaceDeleted object`

    Admin deleted an organization marketplace.

    - `type: optional "marketplace_deleted"`

      default: marketplace_deleted

    - `actor: APIActor or UserActor or UnauthenticatedUserActor or 9 more`

      - `APIActor object`

        - `type: optional "api_actor"`

          default: api_actor

        - `api_key_id: string`

        - `ip_address: string`

        - `user_agent: string`

      - `UserActor object`

        - `type: optional "user_actor"`

          default: user_actor

        - `email_address: string`

          format: email

        - `ip_address: string`

        - `user_agent: string`

        - `user_id: string`

      - `UnauthenticatedUserActor object`

        - `type: optional "unauthenticated_user_actor"`

          default: unauthenticated_user_actor

        - `ip_address: string`

        - `user_agent: string`

        - `unauthenticated_email_address: optional string or null`

          format: email

      - `AnthropicActor object`

        - `type: optional "anthropic_actor"`

          default: anthropic_actor

        - `email_address: optional string or null`

          format: email

      - `SystemActor object`

        Automated background processing performed by Anthropic systems, acting
        without a user or customer credential.

        - `type: optional "system_actor"`

          default: system_actor

        - `service: optional string or null`

          Name of the automated process that performed the action, when known.

      - `AgentActor object`

        An agent acting under its own identity rather than a user's.

        - `type: optional "agent_actor"`

          default: agent_actor

        - `agent_id: string`

          The agent's ID, such as "cagt_01HX...".

      - `AdminAPIKeyActor object`

        - `type: optional "admin_api_key_actor"`

          default: admin_api_key_actor

        - `admin_api_key_id: string`

        - `ip_address: string`

        - `user_agent: string`

      - `ServiceAccountActor object`

        - `type: optional "service_account_actor"`

          default: service_account_actor

        - `ip_address: string`

        - `service_account_id: string`

        - `user_agent: string`

      - `ScimDirectorySyncActor object`

        - `type: optional "scim_directory_sync_actor"`

          default: scim_directory_sync_actor

        - `directory_id: string`

        - `workos_event_id: string`

        - `idp_connection_type: optional string or null`

      - `FederatedIdentityActor object`

        A federated external workload authenticated via a verified OIDC token.

        Carries the verified issuer, subject, and audience claims from the
        presented JWT.

        - `type: optional "federated_identity_actor"`

          default: federated_identity_actor

        - `issuer: string`

        - `subject: string`

        - `audience: optional array of string`

        - `ip_address: optional string or null`

        - `user_agent: optional string or null`

      - `FederatedActor object`

        An external identity asserted by a trusted provider — a cloud-provider
        gateway or a customer-registered federation issuer — acting without an
        Anthropic-provisioned account or service account.

        - `type: optional "federated_actor"`

          default: federated_actor

        - `provider: Aws or Azure or Gcp or Oidc`

          - `Aws object`

            Asserting party: the AWS account the organization is bound to.

            - `type: optional "aws"`

              default: aws

            - `account_id: string`

            - `signed_principal: string`

              The AWS-signed ARN of the IAM principal that requested the token.

          - `Azure object`

            Asserting party: the Azure subscription the organization is bound to.

            - `type: optional "azure"`

              default: azure

            - `subscription_id: string`

          - `Gcp object`

            Asserting party: the GCP project the organization is bound to.

            - `type: optional "gcp"`

              default: gcp

            - `project_number: string`

          - `Oidc object`

            Asserting party: a customer-registered OIDC federation issuer.

            - `type: optional "oidc"`

              default: oidc

            - `issuer: optional string or null`

              The federation issuer's URL. Null when the presented credential failed verification.

        - `ip_address: optional string or null`

        - `subject: optional string or null`

          The provider's verified identifier for the caller; its form depends on the provider.

        - `user_agent: optional string or null`

      - `AttestedDeviceActor object`

        An attested mobile device authenticated via Apple App Attest.

        - `type: optional "attested_device_actor"`

          default: attested_device_actor

        - `external_client_id: string`

        - `kid_hash: string`

        - `ip_address: optional string or null`

        - `user_agent: optional string or null`

    - `marketplace_id: string`

      Tagged ID of the marketplace

    - `id: optional string`

      Unique identifier for the activity e.g. 'activity_abcd1234'

    - `created_at: optional string`

      When this activity occurred.

      format: date-time

    - `organization_id: optional string or null`

      Organization ID this activity is associated with

    - `organization_uuid: optional string or null`

      Organization UUID where the activity occurred. Null when the activity is not tied to an organization (for example, login and logout events or calls to the Compliance API).

  - `MarketplaceManagerRoleAssigned object`

    Admin allowed an RBAC custom role to manage an organization plugin marketplace.

    - `type: optional "marketplace_manager_role_assigned"`

      default: marketplace_manager_role_assigned

    - `actor: APIActor or UserActor or UnauthenticatedUserActor or 9 more`

      - `APIActor object`

        - `type: optional "api_actor"`

          default: api_actor

        - `api_key_id: string`

        - `ip_address: string`

        - `user_agent: string`

      - `UserActor object`

        - `type: optional "user_actor"`

          default: user_actor

        - `email_address: string`

          format: email

        - `ip_address: string`

        - `user_agent: string`

        - `user_id: string`

      - `UnauthenticatedUserActor object`

        - `type: optional "unauthenticated_user_actor"`

          default: unauthenticated_user_actor

        - `ip_address: string`

        - `user_agent: string`

        - `unauthenticated_email_address: optional string or null`

          format: email

      - `AnthropicActor object`

        - `type: optional "anthropic_actor"`

          default: anthropic_actor

        - `email_address: optional string or null`

          format: email

      - `SystemActor object`

        Automated background processing performed by Anthropic systems, acting
        without a user or customer credential.

        - `type: optional "system_actor"`

          default: system_actor

        - `service: optional string or null`

          Name of the automated process that performed the action, when known.

      - `AgentActor object`

        An agent acting under its own identity rather than a user's.

        - `type: optional "agent_actor"`

          default: agent_actor

        - `agent_id: string`

          The agent's ID, such as "cagt_01HX...".

      - `AdminAPIKeyActor object`

        - `type: optional "admin_api_key_actor"`

          default: admin_api_key_actor

        - `admin_api_key_id: string`

        - `ip_address: string`

        - `user_agent: string`

      - `ServiceAccountActor object`

        - `type: optional "service_account_actor"`

          default: service_account_actor

        - `ip_address: string`

        - `service_account_id: string`

        - `user_agent: string`

      - `ScimDirectorySyncActor object`

        - `type: optional "scim_directory_sync_actor"`

          default: scim_directory_sync_actor

        - `directory_id: string`

        - `workos_event_id: string`

        - `idp_connection_type: optional string or null`

      - `FederatedIdentityActor object`

        A federated external workload authenticated via a verified OIDC token.

        Carries the verified issuer, subject, and audience claims from the
        presented JWT.

        - `type: optional "federated_identity_actor"`

          default: federated_identity_actor

        - `issuer: string`

        - `subject: string`

        - `audience: optional array of string`

        - `ip_address: optional string or null`

        - `user_agent: optional string or null`

      - `FederatedActor object`

        An external identity asserted by a trusted provider — a cloud-provider
        gateway or a customer-registered federation issuer — acting without an
        Anthropic-provisioned account or service account.

        - `type: optional "federated_actor"`

          default: federated_actor

        - `provider: Aws or Azure or Gcp or Oidc`

          - `Aws object`

            Asserting party: the AWS account the organization is bound to.

            - `type: optional "aws"`

              default: aws

            - `account_id: string`

            - `signed_principal: string`

              The AWS-signed ARN of the IAM principal that requested the token.

          - `Azure object`

            Asserting party: the Azure subscription the organization is bound to.

            - `type: optional "azure"`

              default: azure

            - `subscription_id: string`

          - `Gcp object`

            Asserting party: the GCP project the organization is bound to.

            - `type: optional "gcp"`

              default: gcp

            - `project_number: string`

          - `Oidc object`

            Asserting party: a customer-registered OIDC federation issuer.

            - `type: optional "oidc"`

              default: oidc

            - `issuer: optional string or null`

              The federation issuer's URL. Null when the presented credential failed verification.

        - `ip_address: optional string or null`

        - `subject: optional string or null`

          The provider's verified identifier for the caller; its form depends on the provider.

        - `user_agent: optional string or null`

      - `AttestedDeviceActor object`

        An attested mobile device authenticated via Apple App Attest.

        - `type: optional "attested_device_actor"`

          default: attested_device_actor

        - `external_client_id: string`

        - `kid_hash: string`

        - `ip_address: optional string or null`

        - `user_agent: optional string or null`

    - `marketplace_id: string`

      Tagged ID of the marketplace the role may now manage

    - `role_id: string`

      Tagged ID of the role

    - `id: optional string`

      Unique identifier for the activity e.g. 'activity_abcd1234'

    - `created_at: optional string`

      When this activity occurred.

      format: date-time

    - `organization_id: optional string or null`

      Organization ID this activity is associated with

    - `organization_uuid: optional string or null`

      Organization UUID where the activity occurred. Null when the activity is not tied to an organization (for example, login and logout events or calls to the Compliance API).

  - `MarketplaceManagerRoleUnassigned object`

    Admin stopped an RBAC custom role from managing an organization plugin marketplace.

    - `type: optional "marketplace_manager_role_unassigned"`

      default: marketplace_manager_role_unassigned

    - `actor: APIActor or UserActor or UnauthenticatedUserActor or 9 more`

      - `APIActor object`

        - `type: optional "api_actor"`

          default: api_actor

        - `api_key_id: string`

        - `ip_address: string`

        - `user_agent: string`

      - `UserActor object`

        - `type: optional "user_actor"`

          default: user_actor

        - `email_address: string`

          format: email

        - `ip_address: string`

        - `user_agent: string`

        - `user_id: string`

      - `UnauthenticatedUserActor object`

        - `type: optional "unauthenticated_user_actor"`

          default: unauthenticated_user_actor

        - `ip_address: string`

        - `user_agent: string`

        - `unauthenticated_email_address: optional string or null`

          format: email

      - `AnthropicActor object`

        - `type: optional "anthropic_actor"`

          default: anthropic_actor

        - `email_address: optional string or null`

          format: email

      - `SystemActor object`

        Automated background processing performed by Anthropic systems, acting
        without a user or customer credential.

        - `type: optional "system_actor"`

          default: system_actor

        - `service: optional string or null`

          Name of the automated process that performed the action, when known.

      - `AgentActor object`

        An agent acting under its own identity rather than a user's.

        - `type: optional "agent_actor"`

          default: agent_actor

        - `agent_id: string`

          The agent's ID, such as "cagt_01HX...".

      - `AdminAPIKeyActor object`

        - `type: optional "admin_api_key_actor"`

          default: admin_api_key_actor

        - `admin_api_key_id: string`

        - `ip_address: string`

        - `user_agent: string`

      - `ServiceAccountActor object`

        - `type: optional "service_account_actor"`

          default: service_account_actor

        - `ip_address: string`

        - `service_account_id: string`

        - `user_agent: string`

      - `ScimDirectorySyncActor object`

        - `type: optional "scim_directory_sync_actor"`

          default: scim_directory_sync_actor

        - `directory_id: string`

        - `workos_event_id: string`

        - `idp_connection_type: optional string or null`

      - `FederatedIdentityActor object`

        A federated external workload authenticated via a verified OIDC token.

        Carries the verified issuer, subject, and audience claims from the
        presented JWT.

        - `type: optional "federated_identity_actor"`

          default: federated_identity_actor

        - `issuer: string`

        - `subject: string`

        - `audience: optional array of string`

        - `ip_address: optional string or null`

        - `user_agent: optional string or null`

      - `FederatedActor object`

        An external identity asserted by a trusted provider — a cloud-provider
        gateway or a customer-registered federation issuer — acting without an
        Anthropic-provisioned account or service account.

        - `type: optional "federated_actor"`

          default: federated_actor

        - `provider: Aws or Azure or Gcp or Oidc`

          - `Aws object`

            Asserting party: the AWS account the organization is bound to.

            - `type: optional "aws"`

              default: aws

            - `account_id: string`

            - `signed_principal: string`

              The AWS-signed ARN of the IAM principal that requested the token.

          - `Azure object`

            Asserting party: the Azure subscription the organization is bound to.

            - `type: optional "azure"`

              default: azure

            - `subscription_id: string`

          - `Gcp object`

            Asserting party: the GCP project the organization is bound to.

            - `type: optional "gcp"`

              default: gcp

            - `project_number: string`

          - `Oidc object`

            Asserting party: a customer-registered OIDC federation issuer.

            - `type: optional "oidc"`

              default: oidc

            - `issuer: optional string or null`

              The federation issuer's URL. Null when the presented credential failed verification.

        - `ip_address: optional string or null`

        - `subject: optional string or null`

          The provider's verified identifier for the caller; its form depends on the provider.

        - `user_agent: optional string or null`

      - `AttestedDeviceActor object`

        An attested mobile device authenticated via Apple App Attest.

        - `type: optional "attested_device_actor"`

          default: attested_device_actor

        - `external_client_id: string`

        - `kid_hash: string`

        - `ip_address: optional string or null`

        - `user_agent: optional string or null`

    - `marketplace_id: string`

      Tagged ID of the marketplace the role no longer manages

    - `role_id: string`

      Tagged ID of the role

    - `id: optional string`

      Unique identifier for the activity e.g. 'activity_abcd1234'

    - `created_at: optional string`

      When this activity occurred.

      format: date-time

    - `organization_id: optional string or null`

      Organization ID this activity is associated with

    - `organization_uuid: optional string or null`

      Organization UUID where the activity occurred. Null when the activity is not tied to an organization (for example, login and logout events or calls to the Compliance API).

  - `MarketplaceUpdated object`

    Admin updated an organization marketplace.

    - `type: optional "marketplace_updated"`

      default: marketplace_updated

    - `actor: APIActor or UserActor or UnauthenticatedUserActor or 9 more`

      - `APIActor object`

        - `type: optional "api_actor"`

          default: api_actor

        - `api_key_id: string`

        - `ip_address: string`

        - `user_agent: string`

      - `UserActor object`

        - `type: optional "user_actor"`

          default: user_actor

        - `email_address: string`

          format: email

        - `ip_address: string`

        - `user_agent: string`

        - `user_id: string`

      - `UnauthenticatedUserActor object`

        - `type: optional "unauthenticated_user_actor"`

          default: unauthenticated_user_actor

        - `ip_address: string`

        - `user_agent: string`

        - `unauthenticated_email_address: optional string or null`

          format: email

      - `AnthropicActor object`

        - `type: optional "anthropic_actor"`

          default: anthropic_actor

        - `email_address: optional string or null`

          format: email

      - `SystemActor object`

        Automated background processing performed by Anthropic systems, acting
        without a user or customer credential.

        - `type: optional "system_actor"`

          default: system_actor

        - `service: optional string or null`

          Name of the automated process that performed the action, when known.

      - `AgentActor object`

        An agent acting under its own identity rather than a user's.

        - `type: optional "agent_actor"`

          default: agent_actor

        - `agent_id: string`

          The agent's ID, such as "cagt_01HX...".

      - `AdminAPIKeyActor object`

        - `type: optional "admin_api_key_actor"`

          default: admin_api_key_actor

        - `admin_api_key_id: string`

        - `ip_address: string`

        - `user_agent: string`

      - `ServiceAccountActor object`

        - `type: optional "service_account_actor"`

          default: service_account_actor

        - `ip_address: string`

        - `service_account_id: string`

        - `user_agent: string`

      - `ScimDirectorySyncActor object`

        - `type: optional "scim_directory_sync_actor"`

          default: scim_directory_sync_actor

        - `directory_id: string`

        - `workos_event_id: string`

        - `idp_connection_type: optional string or null`

      - `FederatedIdentityActor object`

        A federated external workload authenticated via a verified OIDC token.

        Carries the verified issuer, subject, and audience claims from the
        presented JWT.

        - `type: optional "federated_identity_actor"`

          default: federated_identity_actor

        - `issuer: string`

        - `subject: string`

        - `audience: optional array of string`

        - `ip_address: optional string or null`

        - `user_agent: optional string or null`

      - `FederatedActor object`

        An external identity asserted by a trusted provider — a cloud-provider
        gateway or a customer-registered federation issuer — acting without an
        Anthropic-provisioned account or service account.

        - `type: optional "federated_actor"`

          default: federated_actor

        - `provider: Aws or Azure or Gcp or Oidc`

          - `Aws object`

            Asserting party: the AWS account the organization is bound to.

            - `type: optional "aws"`

              default: aws

            - `account_id: string`

            - `signed_principal: string`

              The AWS-signed ARN of the IAM principal that requested the token.

          - `Azure object`

            Asserting party: the Azure subscription the organization is bound to.

            - `type: optional "azure"`

              default: azure

            - `subscription_id: string`

          - `Gcp object`

            Asserting party: the GCP project the organization is bound to.

            - `type: optional "gcp"`

              default: gcp

            - `project_number: string`

          - `Oidc object`

            Asserting party: a customer-registered OIDC federation issuer.

            - `type: optional "oidc"`

              default: oidc

            - `issuer: optional string or null`

              The federation issuer's URL. Null when the presented credential failed verification.

        - `ip_address: optional string or null`

        - `subject: optional string or null`

          The provider's verified identifier for the caller; its form depends on the provider.

        - `user_agent: optional string or null`

      - `AttestedDeviceActor object`

        An attested mobile device authenticated via Apple App Attest.

        - `type: optional "attested_device_actor"`

          default: attested_device_actor

        - `external_client_id: string`

        - `kid_hash: string`

        - `ip_address: optional string or null`

        - `user_agent: optional string or null`

    - `marketplace_id: string`

      Tagged ID of the marketplace

    - `id: optional string`

      Unique identifier for the activity e.g. 'activity_abcd1234'

    - `attestations: optional array of object`

      Legal attestations given with this change, such as "safe_for_phi"; empty when the request carried none.

      - `type: string`

        Attestation type, such as "safe_for_phi" (acceptance of the HIPAA notice shown for the change).

      - `content_hash: string`

        Digest of the legal text that was accepted, identifying its version, as the actor's client reported it (not verified against a known document).

    - `created_at: optional string`

      When this activity occurred.

      format: date-time

    - `organization_id: optional string or null`

      Organization ID this activity is associated with

    - `organization_uuid: optional string or null`

      Organization UUID where the activity occurred. Null when the activity is not tied to an organization (for example, login and logout events or calls to the Compliance API).

    - `updates: optional array of object`

      The setting changes applied in this update; empty for an update that changed no recorded setting (such as a sync)

      - `type: "default_installation_preference" or "unspecified"`

        The marketplace setting that changed

        - `"default_installation_preference"`

        - `"unspecified"`

      - `current_value: string`

        Setting value immediately after this change; empty when the setting is no longer set

      - `previous_value: string`

        Setting value immediately before this change; empty when the setting was not set

  - `MarketplaceWebhookDeleted object`

    Admin removed the GitHub push webhook for a marketplace.

    - `type: optional "marketplace_webhook_deleted"`

      default: marketplace_webhook_deleted

    - `actor: APIActor or UserActor or UnauthenticatedUserActor or 9 more`

      - `APIActor object`

        - `type: optional "api_actor"`

          default: api_actor

        - `api_key_id: string`

        - `ip_address: string`

        - `user_agent: string`

      - `UserActor object`

        - `type: optional "user_actor"`

          default: user_actor

        - `email_address: string`

          format: email

        - `ip_address: string`

        - `user_agent: string`

        - `user_id: string`

      - `UnauthenticatedUserActor object`

        - `type: optional "unauthenticated_user_actor"`

          default: unauthenticated_user_actor

        - `ip_address: string`

        - `user_agent: string`

        - `unauthenticated_email_address: optional string or null`

          format: email

      - `AnthropicActor object`

        - `type: optional "anthropic_actor"`

          default: anthropic_actor

        - `email_address: optional string or null`

          format: email

      - `SystemActor object`

        Automated background processing performed by Anthropic systems, acting
        without a user or customer credential.

        - `type: optional "system_actor"`

          default: system_actor

        - `service: optional string or null`

          Name of the automated process that performed the action, when known.

      - `AgentActor object`

        An agent acting under its own identity rather than a user's.

        - `type: optional "agent_actor"`

          default: agent_actor

        - `agent_id: string`

          The agent's ID, such as "cagt_01HX...".

      - `AdminAPIKeyActor object`

        - `type: optional "admin_api_key_actor"`

          default: admin_api_key_actor

        - `admin_api_key_id: string`

        - `ip_address: string`

        - `user_agent: string`

      - `ServiceAccountActor object`

        - `type: optional "service_account_actor"`

          default: service_account_actor

        - `ip_address: string`

        - `service_account_id: string`

        - `user_agent: string`

      - `ScimDirectorySyncActor object`

        - `type: optional "scim_directory_sync_actor"`

          default: scim_directory_sync_actor

        - `directory_id: string`

        - `workos_event_id: string`

        - `idp_connection_type: optional string or null`

      - `FederatedIdentityActor object`

        A federated external workload authenticated via a verified OIDC token.

        Carries the verified issuer, subject, and audience claims from the
        presented JWT.

        - `type: optional "federated_identity_actor"`

          default: federated_identity_actor

        - `issuer: string`

        - `subject: string`

        - `audience: optional array of string`

        - `ip_address: optional string or null`

        - `user_agent: optional string or null`

      - `FederatedActor object`

        An external identity asserted by a trusted provider — a cloud-provider
        gateway or a customer-registered federation issuer — acting without an
        Anthropic-provisioned account or service account.

        - `type: optional "federated_actor"`

          default: federated_actor

        - `provider: Aws or Azure or Gcp or Oidc`

          - `Aws object`

            Asserting party: the AWS account the organization is bound to.

            - `type: optional "aws"`

              default: aws

            - `account_id: string`

            - `signed_principal: string`

              The AWS-signed ARN of the IAM principal that requested the token.

          - `Azure object`

            Asserting party: the Azure subscription the organization is bound to.

            - `type: optional "azure"`

              default: azure

            - `subscription_id: string`

          - `Gcp object`

            Asserting party: the GCP project the organization is bound to.

            - `type: optional "gcp"`

              default: gcp

            - `project_number: string`

          - `Oidc object`

            Asserting party: a customer-registered OIDC federation issuer.

            - `type: optional "oidc"`

              default: oidc

            - `issuer: optional string or null`

              The federation issuer's URL. Null when the presented credential failed verification.

        - `ip_address: optional string or null`

        - `subject: optional string or null`

          The provider's verified identifier for the caller; its form depends on the provider.

        - `user_agent: optional string or null`

      - `AttestedDeviceActor object`

        An attested mobile device authenticated via Apple App Attest.

        - `type: optional "attested_device_actor"`

          default: attested_device_actor

        - `external_client_id: string`

        - `kid_hash: string`

        - `ip_address: optional string or null`

        - `user_agent: optional string or null`

    - `marketplace_id: string`

      Tagged ID of the marketplace

    - `id: optional string`

      Unique identifier for the activity e.g. 'activity_abcd1234'

    - `created_at: optional string`

      When this activity occurred.

      format: date-time

    - `organization_id: optional string or null`

      Organization ID this activity is associated with

    - `organization_uuid: optional string or null`

      Organization UUID where the activity occurred. Null when the activity is not tied to an organization (for example, login and logout events or calls to the Compliance API).

  - `MarketplaceWebhookProvisioned object`

    Admin provisioned a GitHub push webhook for a marketplace.

    - `type: optional "marketplace_webhook_provisioned"`

      default: marketplace_webhook_provisioned

    - `actor: APIActor or UserActor or UnauthenticatedUserActor or 9 more`

      - `APIActor object`

        - `type: optional "api_actor"`

          default: api_actor

        - `api_key_id: string`

        - `ip_address: string`

        - `user_agent: string`

      - `UserActor object`

        - `type: optional "user_actor"`

          default: user_actor

        - `email_address: string`

          format: email

        - `ip_address: string`

        - `user_agent: string`

        - `user_id: string`

      - `UnauthenticatedUserActor object`

        - `type: optional "unauthenticated_user_actor"`

          default: unauthenticated_user_actor

        - `ip_address: string`

        - `user_agent: string`

        - `unauthenticated_email_address: optional string or null`

          format: email

      - `AnthropicActor object`

        - `type: optional "anthropic_actor"`

          default: anthropic_actor

        - `email_address: optional string or null`

          format: email

      - `SystemActor object`

        Automated background processing performed by Anthropic systems, acting
        without a user or customer credential.

        - `type: optional "system_actor"`

          default: system_actor

        - `service: optional string or null`

          Name of the automated process that performed the action, when known.

      - `AgentActor object`

        An agent acting under its own identity rather than a user's.

        - `type: optional "agent_actor"`

          default: agent_actor

        - `agent_id: string`

          The agent's ID, such as "cagt_01HX...".

      - `AdminAPIKeyActor object`

        - `type: optional "admin_api_key_actor"`

          default: admin_api_key_actor

        - `admin_api_key_id: string`

        - `ip_address: string`

        - `user_agent: string`

      - `ServiceAccountActor object`

        - `type: optional "service_account_actor"`

          default: service_account_actor

        - `ip_address: string`

        - `service_account_id: string`

        - `user_agent: string`

      - `ScimDirectorySyncActor object`

        - `type: optional "scim_directory_sync_actor"`

          default: scim_directory_sync_actor

        - `directory_id: string`

        - `workos_event_id: string`

        - `idp_connection_type: optional string or null`

      - `FederatedIdentityActor object`

        A federated external workload authenticated via a verified OIDC token.

        Carries the verified issuer, subject, and audience claims from the
        presented JWT.

        - `type: optional "federated_identity_actor"`

          default: federated_identity_actor

        - `issuer: string`

        - `subject: string`

        - `audience: optional array of string`

        - `ip_address: optional string or null`

        - `user_agent: optional string or null`

      - `FederatedActor object`

        An external identity asserted by a trusted provider — a cloud-provider
        gateway or a customer-registered federation issuer — acting without an
        Anthropic-provisioned account or service account.

        - `type: optional "federated_actor"`

          default: federated_actor

        - `provider: Aws or Azure or Gcp or Oidc`

          - `Aws object`

            Asserting party: the AWS account the organization is bound to.

            - `type: optional "aws"`

              default: aws

            - `account_id: string`

            - `signed_principal: string`

              The AWS-signed ARN of the IAM principal that requested the token.

          - `Azure object`

            Asserting party: the Azure subscription the organization is bound to.

            - `type: optional "azure"`

              default: azure

            - `subscription_id: string`

          - `Gcp object`

            Asserting party: the GCP project the organization is bound to.

            - `type: optional "gcp"`

              default: gcp

            - `project_number: string`

          - `Oidc object`

            Asserting party: a customer-registered OIDC federation issuer.

            - `type: optional "oidc"`

              default: oidc

            - `issuer: optional string or null`

              The federation issuer's URL. Null when the presented credential failed verification.

        - `ip_address: optional string or null`

        - `subject: optional string or null`

          The provider's verified identifier for the caller; its form depends on the provider.

        - `user_agent: optional string or null`

      - `AttestedDeviceActor object`

        An attested mobile device authenticated via Apple App Attest.

        - `type: optional "attested_device_actor"`

          default: attested_device_actor

        - `external_client_id: string`

        - `kid_hash: string`

        - `ip_address: optional string or null`

        - `user_agent: optional string or null`

    - `marketplace_id: string`

      Tagged ID of the marketplace

    - `id: optional string`

      Unique identifier for the activity e.g. 'activity_abcd1234'

    - `created_at: optional string`

      When this activity occurred.

      format: date-time

    - `github_webhook_id: optional number or null`

      GitHub-assigned webhook ID returned by the hooks API

    - `organization_id: optional string or null`

      Organization ID this activity is associated with

    - `organization_uuid: optional string or null`

      Organization UUID where the activity occurred. Null when the activity is not tied to an organization (for example, login and logout events or calls to the Compliance API).

  - `McpDirectoryServerCreated object`

    The organization created a draft MCP directory listing.

    - `type: optional "mcp_directory_server_created"`

      default: mcp_directory_server_created

    - `actor: APIActor or UserActor or UnauthenticatedUserActor or 9 more`

      - `APIActor object`

        - `type: optional "api_actor"`

          default: api_actor

        - `api_key_id: string`

        - `ip_address: string`

        - `user_agent: string`

      - `UserActor object`

        - `type: optional "user_actor"`

          default: user_actor

        - `email_address: string`

          format: email

        - `ip_address: string`

        - `user_agent: string`

        - `user_id: string`

      - `UnauthenticatedUserActor object`

        - `type: optional "unauthenticated_user_actor"`

          default: unauthenticated_user_actor

        - `ip_address: string`

        - `user_agent: string`

        - `unauthenticated_email_address: optional string or null`

          format: email

      - `AnthropicActor object`

        - `type: optional "anthropic_actor"`

          default: anthropic_actor

        - `email_address: optional string or null`

          format: email

      - `SystemActor object`

        Automated background processing performed by Anthropic systems, acting
        without a user or customer credential.

        - `type: optional "system_actor"`

          default: system_actor

        - `service: optional string or null`

          Name of the automated process that performed the action, when known.

      - `AgentActor object`

        An agent acting under its own identity rather than a user's.

        - `type: optional "agent_actor"`

          default: agent_actor

        - `agent_id: string`

          The agent's ID, such as "cagt_01HX...".

      - `AdminAPIKeyActor object`

        - `type: optional "admin_api_key_actor"`

          default: admin_api_key_actor

        - `admin_api_key_id: string`

        - `ip_address: string`

        - `user_agent: string`

      - `ServiceAccountActor object`

        - `type: optional "service_account_actor"`

          default: service_account_actor

        - `ip_address: string`

        - `service_account_id: string`

        - `user_agent: string`

      - `ScimDirectorySyncActor object`

        - `type: optional "scim_directory_sync_actor"`

          default: scim_directory_sync_actor

        - `directory_id: string`

        - `workos_event_id: string`

        - `idp_connection_type: optional string or null`

      - `FederatedIdentityActor object`

        A federated external workload authenticated via a verified OIDC token.

        Carries the verified issuer, subject, and audience claims from the
        presented JWT.

        - `type: optional "federated_identity_actor"`

          default: federated_identity_actor

        - `issuer: string`

        - `subject: string`

        - `audience: optional array of string`

        - `ip_address: optional string or null`

        - `user_agent: optional string or null`

      - `FederatedActor object`

        An external identity asserted by a trusted provider — a cloud-provider
        gateway or a customer-registered federation issuer — acting without an
        Anthropic-provisioned account or service account.

        - `type: optional "federated_actor"`

          default: federated_actor

        - `provider: Aws or Azure or Gcp or Oidc`

          - `Aws object`

            Asserting party: the AWS account the organization is bound to.

            - `type: optional "aws"`

              default: aws

            - `account_id: string`

            - `signed_principal: string`

              The AWS-signed ARN of the IAM principal that requested the token.

          - `Azure object`

            Asserting party: the Azure subscription the organization is bound to.

            - `type: optional "azure"`

              default: azure

            - `subscription_id: string`

          - `Gcp object`

            Asserting party: the GCP project the organization is bound to.

            - `type: optional "gcp"`

              default: gcp

            - `project_number: string`

          - `Oidc object`

            Asserting party: a customer-registered OIDC federation issuer.

            - `type: optional "oidc"`

              default: oidc

            - `issuer: optional string or null`

              The federation issuer's URL. Null when the presented credential failed verification.

        - `ip_address: optional string or null`

        - `subject: optional string or null`

          The provider's verified identifier for the caller; its form depends on the provider.

        - `user_agent: optional string or null`

      - `AttestedDeviceActor object`

        An attested mobile device authenticated via Apple App Attest.

        - `type: optional "attested_device_actor"`

          default: attested_device_actor

        - `external_client_id: string`

        - `kid_hash: string`

        - `ip_address: optional string or null`

        - `user_agent: optional string or null`

    - `mcp_directory_server_id: string`

      Tagged ID of the MCP directory listing

    - `id: optional string`

      Unique identifier for the activity e.g. 'activity_abcd1234'

    - `created_at: optional string`

      When this activity occurred.

      format: date-time

    - `organization_id: optional string or null`

      Organization ID this activity is associated with

    - `organization_uuid: optional string or null`

      Organization UUID where the activity occurred. Null when the activity is not tied to an organization (for example, login and logout events or calls to the Compliance API).

  - `McpDirectoryServerDeleted object`

    The organization deleted its MCP directory listing.

    - `type: optional "mcp_directory_server_deleted"`

      default: mcp_directory_server_deleted

    - `actor: APIActor or UserActor or UnauthenticatedUserActor or 9 more`

      - `APIActor object`

        - `type: optional "api_actor"`

          default: api_actor

        - `api_key_id: string`

        - `ip_address: string`

        - `user_agent: string`

      - `UserActor object`

        - `type: optional "user_actor"`

          default: user_actor

        - `email_address: string`

          format: email

        - `ip_address: string`

        - `user_agent: string`

        - `user_id: string`

      - `UnauthenticatedUserActor object`

        - `type: optional "unauthenticated_user_actor"`

          default: unauthenticated_user_actor

        - `ip_address: string`

        - `user_agent: string`

        - `unauthenticated_email_address: optional string or null`

          format: email

      - `AnthropicActor object`

        - `type: optional "anthropic_actor"`

          default: anthropic_actor

        - `email_address: optional string or null`

          format: email

      - `SystemActor object`

        Automated background processing performed by Anthropic systems, acting
        without a user or customer credential.

        - `type: optional "system_actor"`

          default: system_actor

        - `service: optional string or null`

          Name of the automated process that performed the action, when known.

      - `AgentActor object`

        An agent acting under its own identity rather than a user's.

        - `type: optional "agent_actor"`

          default: agent_actor

        - `agent_id: string`

          The agent's ID, such as "cagt_01HX...".

      - `AdminAPIKeyActor object`

        - `type: optional "admin_api_key_actor"`

          default: admin_api_key_actor

        - `admin_api_key_id: string`

        - `ip_address: string`

        - `user_agent: string`

      - `ServiceAccountActor object`

        - `type: optional "service_account_actor"`

          default: service_account_actor

        - `ip_address: string`

        - `service_account_id: string`

        - `user_agent: string`

      - `ScimDirectorySyncActor object`

        - `type: optional "scim_directory_sync_actor"`

          default: scim_directory_sync_actor

        - `directory_id: string`

        - `workos_event_id: string`

        - `idp_connection_type: optional string or null`

      - `FederatedIdentityActor object`

        A federated external workload authenticated via a verified OIDC token.

        Carries the verified issuer, subject, and audience claims from the
        presented JWT.

        - `type: optional "federated_identity_actor"`

          default: federated_identity_actor

        - `issuer: string`

        - `subject: string`

        - `audience: optional array of string`

        - `ip_address: optional string or null`

        - `user_agent: optional string or null`

      - `FederatedActor object`

        An external identity asserted by a trusted provider — a cloud-provider
        gateway or a customer-registered federation issuer — acting without an
        Anthropic-provisioned account or service account.

        - `type: optional "federated_actor"`

          default: federated_actor

        - `provider: Aws or Azure or Gcp or Oidc`

          - `Aws object`

            Asserting party: the AWS account the organization is bound to.

            - `type: optional "aws"`

              default: aws

            - `account_id: string`

            - `signed_principal: string`

              The AWS-signed ARN of the IAM principal that requested the token.

          - `Azure object`

            Asserting party: the Azure subscription the organization is bound to.

            - `type: optional "azure"`

              default: azure

            - `subscription_id: string`

          - `Gcp object`

            Asserting party: the GCP project the organization is bound to.

            - `type: optional "gcp"`

              default: gcp

            - `project_number: string`

          - `Oidc object`

            Asserting party: a customer-registered OIDC federation issuer.

            - `type: optional "oidc"`

              default: oidc

            - `issuer: optional string or null`

              The federation issuer's URL. Null when the presented credential failed verification.

        - `ip_address: optional string or null`

        - `subject: optional string or null`

          The provider's verified identifier for the caller; its form depends on the provider.

        - `user_agent: optional string or null`

      - `AttestedDeviceActor object`

        An attested mobile device authenticated via Apple App Attest.

        - `type: optional "attested_device_actor"`

          default: attested_device_actor

        - `external_client_id: string`

        - `kid_hash: string`

        - `ip_address: optional string or null`

        - `user_agent: optional string or null`

    - `mcp_directory_server_id: string`

      Tagged ID of the MCP directory listing

    - `id: optional string`

      Unique identifier for the activity e.g. 'activity_abcd1234'

    - `created_at: optional string`

      When this activity occurred.

      format: date-time

    - `organization_id: optional string or null`

      Organization ID this activity is associated with

    - `organization_uuid: optional string or null`

      Organization UUID where the activity occurred. Null when the activity is not tied to an organization (for example, login and logout events or calls to the Compliance API).

  - `McpDirectoryServerPublished object`

    The organization published its approved MCP directory listing.

    - `type: optional "mcp_directory_server_published"`

      default: mcp_directory_server_published

    - `actor: APIActor or UserActor or UnauthenticatedUserActor or 9 more`

      - `APIActor object`

        - `type: optional "api_actor"`

          default: api_actor

        - `api_key_id: string`

        - `ip_address: string`

        - `user_agent: string`

      - `UserActor object`

        - `type: optional "user_actor"`

          default: user_actor

        - `email_address: string`

          format: email

        - `ip_address: string`

        - `user_agent: string`

        - `user_id: string`

      - `UnauthenticatedUserActor object`

        - `type: optional "unauthenticated_user_actor"`

          default: unauthenticated_user_actor

        - `ip_address: string`

        - `user_agent: string`

        - `unauthenticated_email_address: optional string or null`

          format: email

      - `AnthropicActor object`

        - `type: optional "anthropic_actor"`

          default: anthropic_actor

        - `email_address: optional string or null`

          format: email

      - `SystemActor object`

        Automated background processing performed by Anthropic systems, acting
        without a user or customer credential.

        - `type: optional "system_actor"`

          default: system_actor

        - `service: optional string or null`

          Name of the automated process that performed the action, when known.

      - `AgentActor object`

        An agent acting under its own identity rather than a user's.

        - `type: optional "agent_actor"`

          default: agent_actor

        - `agent_id: string`

          The agent's ID, such as "cagt_01HX...".

      - `AdminAPIKeyActor object`

        - `type: optional "admin_api_key_actor"`

          default: admin_api_key_actor

        - `admin_api_key_id: string`

        - `ip_address: string`

        - `user_agent: string`

      - `ServiceAccountActor object`

        - `type: optional "service_account_actor"`

          default: service_account_actor

        - `ip_address: string`

        - `service_account_id: string`

        - `user_agent: string`

      - `ScimDirectorySyncActor object`

        - `type: optional "scim_directory_sync_actor"`

          default: scim_directory_sync_actor

        - `directory_id: string`

        - `workos_event_id: string`

        - `idp_connection_type: optional string or null`

      - `FederatedIdentityActor object`

        A federated external workload authenticated via a verified OIDC token.

        Carries the verified issuer, subject, and audience claims from the
        presented JWT.

        - `type: optional "federated_identity_actor"`

          default: federated_identity_actor

        - `issuer: string`

        - `subject: string`

        - `audience: optional array of string`

        - `ip_address: optional string or null`

        - `user_agent: optional string or null`

      - `FederatedActor object`

        An external identity asserted by a trusted provider — a cloud-provider
        gateway or a customer-registered federation issuer — acting without an
        Anthropic-provisioned account or service account.

        - `type: optional "federated_actor"`

          default: federated_actor

        - `provider: Aws or Azure or Gcp or Oidc`

          - `Aws object`

            Asserting party: the AWS account the organization is bound to.

            - `type: optional "aws"`

              default: aws

            - `account_id: string`

            - `signed_principal: string`

              The AWS-signed ARN of the IAM principal that requested the token.

          - `Azure object`

            Asserting party: the Azure subscription the organization is bound to.

            - `type: optional "azure"`

              default: azure

            - `subscription_id: string`

          - `Gcp object`

            Asserting party: the GCP project the organization is bound to.

            - `type: optional "gcp"`

              default: gcp

            - `project_number: string`

          - `Oidc object`

            Asserting party: a customer-registered OIDC federation issuer.

            - `type: optional "oidc"`

              default: oidc

            - `issuer: optional string or null`

              The federation issuer's URL. Null when the presented credential failed verification.

        - `ip_address: optional string or null`

        - `subject: optional string or null`

          The provider's verified identifier for the caller; its form depends on the provider.

        - `user_agent: optional string or null`

      - `AttestedDeviceActor object`

        An attested mobile device authenticated via Apple App Attest.

        - `type: optional "attested_device_actor"`

          default: attested_device_actor

        - `external_client_id: string`

        - `kid_hash: string`

        - `ip_address: optional string or null`

        - `user_agent: optional string or null`

    - `mcp_directory_server_id: string`

      Tagged ID of the MCP directory listing

    - `mcp_directory_server_name: string`

      Display name of the MCP directory listing

    - `id: optional string`

      Unique identifier for the activity e.g. 'activity_abcd1234'

    - `created_at: optional string`

      When this activity occurred.

      format: date-time

    - `organization_id: optional string or null`

      Organization ID this activity is associated with

    - `organization_uuid: optional string or null`

      Organization UUID where the activity occurred. Null when the activity is not tied to an organization (for example, login and logout events or calls to the Compliance API).

  - `McpDirectoryServerUpdated object`

    The organization changed its MCP directory listing.

    - `type: optional "mcp_directory_server_updated"`

      default: mcp_directory_server_updated

    - `action: "credential_cleared" or "credential_rotated" or "credential_set" or 4 more`

      What changed (values may be added over time): `edited` (the listing, or the information kept for its review, was saved; most edits to a published listing then wait for review), `submitted` (a draft listing was sent for review), `pending_edit_discarded` (an edit that was not yet published was discarded), `credential_set` (a sign-in credential was stored for the listing), `credential_rotated` (a stored credential was replaced) or `credential_cleared` (a stored credential was removed). When it isn't known what was stored before, `credential_set` can also mean a client ID that was already there, `credential_rotated` a credential stored for the first time, and `credential_cleared` a removal of something that wasn't there.

      - `"credential_cleared"`

      - `"credential_rotated"`

      - `"credential_set"`

      - `"edited"`

      - `"pending_edit_discarded"`

      - `"submitted"`

      - `"unspecified"`

    - `actor: APIActor or UserActor or UnauthenticatedUserActor or 9 more`

      - `APIActor object`

        - `type: optional "api_actor"`

          default: api_actor

        - `api_key_id: string`

        - `ip_address: string`

        - `user_agent: string`

      - `UserActor object`

        - `type: optional "user_actor"`

          default: user_actor

        - `email_address: string`

          format: email

        - `ip_address: string`

        - `user_agent: string`

        - `user_id: string`

      - `UnauthenticatedUserActor object`

        - `type: optional "unauthenticated_user_actor"`

          default: unauthenticated_user_actor

        - `ip_address: string`

        - `user_agent: string`

        - `unauthenticated_email_address: optional string or null`

          format: email

      - `AnthropicActor object`

        - `type: optional "anthropic_actor"`

          default: anthropic_actor

        - `email_address: optional string or null`

          format: email

      - `SystemActor object`

        Automated background processing performed by Anthropic systems, acting
        without a user or customer credential.

        - `type: optional "system_actor"`

          default: system_actor

        - `service: optional string or null`

          Name of the automated process that performed the action, when known.

      - `AgentActor object`

        An agent acting under its own identity rather than a user's.

        - `type: optional "agent_actor"`

          default: agent_actor

        - `agent_id: string`

          The agent's ID, such as "cagt_01HX...".

      - `AdminAPIKeyActor object`

        - `type: optional "admin_api_key_actor"`

          default: admin_api_key_actor

        - `admin_api_key_id: string`

        - `ip_address: string`

        - `user_agent: string`

      - `ServiceAccountActor object`

        - `type: optional "service_account_actor"`

          default: service_account_actor

        - `ip_address: string`

        - `service_account_id: string`

        - `user_agent: string`

      - `ScimDirectorySyncActor object`

        - `type: optional "scim_directory_sync_actor"`

          default: scim_directory_sync_actor

        - `directory_id: string`

        - `workos_event_id: string`

        - `idp_connection_type: optional string or null`

      - `FederatedIdentityActor object`

        A federated external workload authenticated via a verified OIDC token.

        Carries the verified issuer, subject, and audience claims from the
        presented JWT.

        - `type: optional "federated_identity_actor"`

          default: federated_identity_actor

        - `issuer: string`

        - `subject: string`

        - `audience: optional array of string`

        - `ip_address: optional string or null`

        - `user_agent: optional string or null`

      - `FederatedActor object`

        An external identity asserted by a trusted provider — a cloud-provider
        gateway or a customer-registered federation issuer — acting without an
        Anthropic-provisioned account or service account.

        - `type: optional "federated_actor"`

          default: federated_actor

        - `provider: Aws or Azure or Gcp or Oidc`

          - `Aws object`

            Asserting party: the AWS account the organization is bound to.

            - `type: optional "aws"`

              default: aws

            - `account_id: string`

            - `signed_principal: string`

              The AWS-signed ARN of the IAM principal that requested the token.

          - `Azure object`

            Asserting party: the Azure subscription the organization is bound to.

            - `type: optional "azure"`

              default: azure

            - `subscription_id: string`

          - `Gcp object`

            Asserting party: the GCP project the organization is bound to.

            - `type: optional "gcp"`

              default: gcp

            - `project_number: string`

          - `Oidc object`

            Asserting party: a customer-registered OIDC federation issuer.

            - `type: optional "oidc"`

              default: oidc

            - `issuer: optional string or null`

              The federation issuer's URL. Null when the presented credential failed verification.

        - `ip_address: optional string or null`

        - `subject: optional string or null`

          The provider's verified identifier for the caller; its form depends on the provider.

        - `user_agent: optional string or null`

      - `AttestedDeviceActor object`

        An attested mobile device authenticated via Apple App Attest.

        - `type: optional "attested_device_actor"`

          default: attested_device_actor

        - `external_client_id: string`

        - `kid_hash: string`

        - `ip_address: optional string or null`

        - `user_agent: optional string or null`

    - `mcp_directory_server_id: string`

      Tagged ID of the MCP directory listing

    - `id: optional string`

      Unique identifier for the activity e.g. 'activity_abcd1234'

    - `created_at: optional string`

      When this activity occurred.

      format: date-time

    - `credential_types: optional array of "client_id" or "client_secret" or "header" or "unspecified"`

      For a credential action, the kinds of credential that changed. Values, client IDs and header names aren't recorded.

      - `"client_id"`

      - `"client_secret"`

      - `"header"`

      - `"unspecified"`

    - `organization_id: optional string or null`

      Organization ID this activity is associated with

    - `organization_uuid: optional string or null`

      Organization UUID where the activity occurred. Null when the activity is not tied to an organization (for example, login and logout events or calls to the Compliance API).

  - `McpServerCreated object`

    An MCP server was added to the organization.

    - `type: optional "mcp_server_created"`

      default: mcp_server_created

    - `actor: APIActor or UserActor or UnauthenticatedUserActor or 9 more`

      - `APIActor object`

        - `type: optional "api_actor"`

          default: api_actor

        - `api_key_id: string`

        - `ip_address: string`

        - `user_agent: string`

      - `UserActor object`

        - `type: optional "user_actor"`

          default: user_actor

        - `email_address: string`

          format: email

        - `ip_address: string`

        - `user_agent: string`

        - `user_id: string`

      - `UnauthenticatedUserActor object`

        - `type: optional "unauthenticated_user_actor"`

          default: unauthenticated_user_actor

        - `ip_address: string`

        - `user_agent: string`

        - `unauthenticated_email_address: optional string or null`

          format: email

      - `AnthropicActor object`

        - `type: optional "anthropic_actor"`

          default: anthropic_actor

        - `email_address: optional string or null`

          format: email

      - `SystemActor object`

        Automated background processing performed by Anthropic systems, acting
        without a user or customer credential.

        - `type: optional "system_actor"`

          default: system_actor

        - `service: optional string or null`

          Name of the automated process that performed the action, when known.

      - `AgentActor object`

        An agent acting under its own identity rather than a user's.

        - `type: optional "agent_actor"`

          default: agent_actor

        - `agent_id: string`

          The agent's ID, such as "cagt_01HX...".

      - `AdminAPIKeyActor object`

        - `type: optional "admin_api_key_actor"`

          default: admin_api_key_actor

        - `admin_api_key_id: string`

        - `ip_address: string`

        - `user_agent: string`

      - `ServiceAccountActor object`

        - `type: optional "service_account_actor"`

          default: service_account_actor

        - `ip_address: string`

        - `service_account_id: string`

        - `user_agent: string`

      - `ScimDirectorySyncActor object`

        - `type: optional "scim_directory_sync_actor"`

          default: scim_directory_sync_actor

        - `directory_id: string`

        - `workos_event_id: string`

        - `idp_connection_type: optional string or null`

      - `FederatedIdentityActor object`

        A federated external workload authenticated via a verified OIDC token.

        Carries the verified issuer, subject, and audience claims from the
        presented JWT.

        - `type: optional "federated_identity_actor"`

          default: federated_identity_actor

        - `issuer: string`

        - `subject: string`

        - `audience: optional array of string`

        - `ip_address: optional string or null`

        - `user_agent: optional string or null`

      - `FederatedActor object`

        An external identity asserted by a trusted provider — a cloud-provider
        gateway or a customer-registered federation issuer — acting without an
        Anthropic-provisioned account or service account.

        - `type: optional "federated_actor"`

          default: federated_actor

        - `provider: Aws or Azure or Gcp or Oidc`

          - `Aws object`

            Asserting party: the AWS account the organization is bound to.

            - `type: optional "aws"`

              default: aws

            - `account_id: string`

            - `signed_principal: string`

              The AWS-signed ARN of the IAM principal that requested the token.

          - `Azure object`

            Asserting party: the Azure subscription the organization is bound to.

            - `type: optional "azure"`

              default: azure

            - `subscription_id: string`

          - `Gcp object`

            Asserting party: the GCP project the organization is bound to.

            - `type: optional "gcp"`

              default: gcp

            - `project_number: string`

          - `Oidc object`

            Asserting party: a customer-registered OIDC federation issuer.

            - `type: optional "oidc"`

              default: oidc

            - `issuer: optional string or null`

              The federation issuer's URL. Null when the presented credential failed verification.

        - `ip_address: optional string or null`

        - `subject: optional string or null`

          The provider's verified identifier for the caller; its form depends on the provider.

        - `user_agent: optional string or null`

      - `AttestedDeviceActor object`

        An attested mobile device authenticated via Apple App Attest.

        - `type: optional "attested_device_actor"`

          default: attested_device_actor

        - `external_client_id: string`

        - `kid_hash: string`

        - `ip_address: optional string or null`

        - `user_agent: optional string or null`

    - `mcp_server_id: string`

      Tagged ID of the MCP server

    - `mcp_server_name: string`

      Display name of the MCP server

    - `id: optional string`

      Unique identifier for the activity e.g. 'activity_abcd1234'

    - `attestations: optional array of object`

      Legal attestations given with this change, such as "safe_for_phi"; empty when the request carried none.

      - `type: string`

        Attestation type, such as "safe_for_phi" (acceptance of the HIPAA notice shown for the change).

      - `content_hash: string`

        Digest of the legal text that was accepted, identifying its version, as the actor's client reported it (not verified against a known document).

    - `auth_method_type: optional "no_auth" or "oauth" or "static_headers" or "unspecified" or null`

      How the connector authenticates, when the request declared it. Absent otherwise.

      - `"no_auth"`

      - `"oauth"`

      - `"static_headers"`

      - `"unspecified"`

    - `created_at: optional string`

      When this activity occurred.

      format: date-time

    - `header_count: optional number or null`

      How many request headers the request declared, when it declared an auth method or no auth. Absent otherwise.

    - `organization_id: optional string or null`

      Organization ID this activity is associated with

    - `organization_uuid: optional string or null`

      Organization UUID where the activity occurred. Null when the activity is not tied to an organization (for example, login and logout events or calls to the Compliance API).

  - `McpServerDeleted object`

    An MCP server was removed from the organization.

    - `type: optional "mcp_server_deleted"`

      default: mcp_server_deleted

    - `actor: APIActor or UserActor or UnauthenticatedUserActor or 9 more`

      - `APIActor object`

        - `type: optional "api_actor"`

          default: api_actor

        - `api_key_id: string`

        - `ip_address: string`

        - `user_agent: string`

      - `UserActor object`

        - `type: optional "user_actor"`

          default: user_actor

        - `email_address: string`

          format: email

        - `ip_address: string`

        - `user_agent: string`

        - `user_id: string`

      - `UnauthenticatedUserActor object`

        - `type: optional "unauthenticated_user_actor"`

          default: unauthenticated_user_actor

        - `ip_address: string`

        - `user_agent: string`

        - `unauthenticated_email_address: optional string or null`

          format: email

      - `AnthropicActor object`

        - `type: optional "anthropic_actor"`

          default: anthropic_actor

        - `email_address: optional string or null`

          format: email

      - `SystemActor object`

        Automated background processing performed by Anthropic systems, acting
        without a user or customer credential.

        - `type: optional "system_actor"`

          default: system_actor

        - `service: optional string or null`

          Name of the automated process that performed the action, when known.

      - `AgentActor object`

        An agent acting under its own identity rather than a user's.

        - `type: optional "agent_actor"`

          default: agent_actor

        - `agent_id: string`

          The agent's ID, such as "cagt_01HX...".

      - `AdminAPIKeyActor object`

        - `type: optional "admin_api_key_actor"`

          default: admin_api_key_actor

        - `admin_api_key_id: string`

        - `ip_address: string`

        - `user_agent: string`

      - `ServiceAccountActor object`

        - `type: optional "service_account_actor"`

          default: service_account_actor

        - `ip_address: string`

        - `service_account_id: string`

        - `user_agent: string`

      - `ScimDirectorySyncActor object`

        - `type: optional "scim_directory_sync_actor"`

          default: scim_directory_sync_actor

        - `directory_id: string`

        - `workos_event_id: string`

        - `idp_connection_type: optional string or null`

      - `FederatedIdentityActor object`

        A federated external workload authenticated via a verified OIDC token.

        Carries the verified issuer, subject, and audience claims from the
        presented JWT.

        - `type: optional "federated_identity_actor"`

          default: federated_identity_actor

        - `issuer: string`

        - `subject: string`

        - `audience: optional array of string`

        - `ip_address: optional string or null`

        - `user_agent: optional string or null`

      - `FederatedActor object`

        An external identity asserted by a trusted provider — a cloud-provider
        gateway or a customer-registered federation issuer — acting without an
        Anthropic-provisioned account or service account.

        - `type: optional "federated_actor"`

          default: federated_actor

        - `provider: Aws or Azure or Gcp or Oidc`

          - `Aws object`

            Asserting party: the AWS account the organization is bound to.

            - `type: optional "aws"`

              default: aws

            - `account_id: string`

            - `signed_principal: string`

              The AWS-signed ARN of the IAM principal that requested the token.

          - `Azure object`

            Asserting party: the Azure subscription the organization is bound to.

            - `type: optional "azure"`

              default: azure

            - `subscription_id: string`

          - `Gcp object`

            Asserting party: the GCP project the organization is bound to.

            - `type: optional "gcp"`

              default: gcp

            - `project_number: string`

          - `Oidc object`

            Asserting party: a customer-registered OIDC federation issuer.

            - `type: optional "oidc"`

              default: oidc

            - `issuer: optional string or null`

              The federation issuer's URL. Null when the presented credential failed verification.

        - `ip_address: optional string or null`

        - `subject: optional string or null`

          The provider's verified identifier for the caller; its form depends on the provider.

        - `user_agent: optional string or null`

      - `AttestedDeviceActor object`

        An attested mobile device authenticated via Apple App Attest.

        - `type: optional "attested_device_actor"`

          default: attested_device_actor

        - `external_client_id: string`

        - `kid_hash: string`

        - `ip_address: optional string or null`

        - `user_agent: optional string or null`

    - `mcp_server_id: string`

      Tagged ID of the MCP server

    - `mcp_server_name: string`

      Display name of the MCP server

    - `id: optional string`

      Unique identifier for the activity e.g. 'activity_abcd1234'

    - `created_at: optional string`

      When this activity occurred.

      format: date-time

    - `organization_id: optional string or null`

      Organization ID this activity is associated with

    - `organization_uuid: optional string or null`

      Organization UUID where the activity occurred. Null when the activity is not tied to an organization (for example, login and logout events or calls to the Compliance API).

  - `McpServerManagedAuthIssuerRegistered object`

    An administrator asked an MCP server's authorization server to trust an identity issuer for the organization's enterprise managed authorization (auto-connect); the event is recorded whether the server accepted the request, refused it or gave no clear answer. Most attempts that ended before Claude tried to send the request, for example because the administrator declined at the authorization server's sign-in page, are not recorded, and rarely an attempt that got further may also go unrecorded.

    - `type: optional "mcp_server_managed_auth_issuer_registered"`

      default: mcp_server_managed_auth_issuer_registered

    - `actor: APIActor or UserActor or UnauthenticatedUserActor or 9 more`

      - `APIActor object`

        - `type: optional "api_actor"`

          default: api_actor

        - `api_key_id: string`

        - `ip_address: string`

        - `user_agent: string`

      - `UserActor object`

        - `type: optional "user_actor"`

          default: user_actor

        - `email_address: string`

          format: email

        - `ip_address: string`

        - `user_agent: string`

        - `user_id: string`

      - `UnauthenticatedUserActor object`

        - `type: optional "unauthenticated_user_actor"`

          default: unauthenticated_user_actor

        - `ip_address: string`

        - `user_agent: string`

        - `unauthenticated_email_address: optional string or null`

          format: email

      - `AnthropicActor object`

        - `type: optional "anthropic_actor"`

          default: anthropic_actor

        - `email_address: optional string or null`

          format: email

      - `SystemActor object`

        Automated background processing performed by Anthropic systems, acting
        without a user or customer credential.

        - `type: optional "system_actor"`

          default: system_actor

        - `service: optional string or null`

          Name of the automated process that performed the action, when known.

      - `AgentActor object`

        An agent acting under its own identity rather than a user's.

        - `type: optional "agent_actor"`

          default: agent_actor

        - `agent_id: string`

          The agent's ID, such as "cagt_01HX...".

      - `AdminAPIKeyActor object`

        - `type: optional "admin_api_key_actor"`

          default: admin_api_key_actor

        - `admin_api_key_id: string`

        - `ip_address: string`

        - `user_agent: string`

      - `ServiceAccountActor object`

        - `type: optional "service_account_actor"`

          default: service_account_actor

        - `ip_address: string`

        - `service_account_id: string`

        - `user_agent: string`

      - `ScimDirectorySyncActor object`

        - `type: optional "scim_directory_sync_actor"`

          default: scim_directory_sync_actor

        - `directory_id: string`

        - `workos_event_id: string`

        - `idp_connection_type: optional string or null`

      - `FederatedIdentityActor object`

        A federated external workload authenticated via a verified OIDC token.

        Carries the verified issuer, subject, and audience claims from the
        presented JWT.

        - `type: optional "federated_identity_actor"`

          default: federated_identity_actor

        - `issuer: string`

        - `subject: string`

        - `audience: optional array of string`

        - `ip_address: optional string or null`

        - `user_agent: optional string or null`

      - `FederatedActor object`

        An external identity asserted by a trusted provider — a cloud-provider
        gateway or a customer-registered federation issuer — acting without an
        Anthropic-provisioned account or service account.

        - `type: optional "federated_actor"`

          default: federated_actor

        - `provider: Aws or Azure or Gcp or Oidc`

          - `Aws object`

            Asserting party: the AWS account the organization is bound to.

            - `type: optional "aws"`

              default: aws

            - `account_id: string`

            - `signed_principal: string`

              The AWS-signed ARN of the IAM principal that requested the token.

          - `Azure object`

            Asserting party: the Azure subscription the organization is bound to.

            - `type: optional "azure"`

              default: azure

            - `subscription_id: string`

          - `Gcp object`

            Asserting party: the GCP project the organization is bound to.

            - `type: optional "gcp"`

              default: gcp

            - `project_number: string`

          - `Oidc object`

            Asserting party: a customer-registered OIDC federation issuer.

            - `type: optional "oidc"`

              default: oidc

            - `issuer: optional string or null`

              The federation issuer's URL. Null when the presented credential failed verification.

        - `ip_address: optional string or null`

        - `subject: optional string or null`

          The provider's verified identifier for the caller; its form depends on the provider.

        - `user_agent: optional string or null`

      - `AttestedDeviceActor object`

        An attested mobile device authenticated via Apple App Attest.

        - `type: optional "attested_device_actor"`

          default: attested_device_actor

        - `external_client_id: string`

        - `kid_hash: string`

        - `ip_address: optional string or null`

        - `user_agent: optional string or null`

    - `managed_auth_mode: string`

      The managed-authorization mode of the request: "claude" (Claude-issued auth, where Claude issues the identity assertions) or "sso" (IdP-managed auth, where the organization's identity provider issues them).

    - `mcp_server_id: string`

      Tagged ID of the MCP server, for example "mcpsrv_01Ab...".

    - `outcome: "refused" or "success" or "unconfirmed" or "unspecified"`

      How the request ended. "success": the authorization server accepted the issuer. "refused": it answered with a refusal. "unconfirmed": no clear answer came back, so the issuer may or may not be trusted; to find out, ask the connected service behind the MCP server. "unspecified" is never emitted.

      - `"refused"`

      - `"success"`

      - `"unconfirmed"`

      - `"unspecified"`

    - `result_code: string`

      A more specific code for how the request ended. With outcome "success": "success". With "refused": "access_denied" or "issuer_in_use" (error codes the authorization server returned: it refused the request as not permitted, or reported that the issuer is already registered) or "authorization_server_rejected" (any other refusal). With "unconfirmed": "authorization_server_unavailable" (it could not be reached, did not answer in time, answered with a server error, or sent an answer too long to read), "authorization_server_redirected" (it answered with a redirect, which is not followed), "authorization_server_invalid_response" (its answer could not be understood) or "internal_error" (an error at Anthropic, so it is not known whether the request was sent). Values may be added over time; treat an unrecognized value according to outcome.

    - `id: optional string`

      Unique identifier for the activity e.g. 'activity_abcd1234'

    - `correlation_id: optional string or null`

      An opaque identifier customers can quote when contacting Anthropic support about this request.

    - `created_at: optional string`

      When this activity occurred.

      format: date-time

    - `identity_assertion_issuer: optional string or null`

      The issuer the authorization server was asked to trust: Claude's issuer for the organization in "claude" mode, or the issuer of the organization's identity provider in "sso" mode. Always present when outcome is "success"; otherwise only when the request may have reached the authorization server.

    - `mcp_server_name: optional string or null`

      The MCP server's display name at the time of the request, when available.

    - `organization_id: optional string or null`

      Organization ID this activity is associated with

    - `organization_uuid: optional string or null`

      Organization UUID where the activity occurred. Null when the activity is not tied to an organization (for example, login and logout events or calls to the Compliance API).

  - `McpServerManagedAuthTokenExchanged object`

    A user attempted to obtain an access token for an MCP server via enterprise managed authorization (auto-connect). This event reports the outcomes of attempted token exchanges. Repeated failures with the same cause may be reported once until the cause changes, and requests refused before a token exchange is attempted are not reported, except the "connector_scope_not_granted" and "identity_assertion_refused" failures described under error_type.

    - `type: optional "mcp_server_managed_auth_token_exchanged"`

      default: mcp_server_managed_auth_token_exchanged

    - `actor: APIActor or UserActor or UnauthenticatedUserActor or 9 more`

      - `APIActor object`

        - `type: optional "api_actor"`

          default: api_actor

        - `api_key_id: string`

        - `ip_address: string`

        - `user_agent: string`

      - `UserActor object`

        - `type: optional "user_actor"`

          default: user_actor

        - `email_address: string`

          format: email

        - `ip_address: string`

        - `user_agent: string`

        - `user_id: string`

      - `UnauthenticatedUserActor object`

        - `type: optional "unauthenticated_user_actor"`

          default: unauthenticated_user_actor

        - `ip_address: string`

        - `user_agent: string`

        - `unauthenticated_email_address: optional string or null`

          format: email

      - `AnthropicActor object`

        - `type: optional "anthropic_actor"`

          default: anthropic_actor

        - `email_address: optional string or null`

          format: email

      - `SystemActor object`

        Automated background processing performed by Anthropic systems, acting
        without a user or customer credential.

        - `type: optional "system_actor"`

          default: system_actor

        - `service: optional string or null`

          Name of the automated process that performed the action, when known.

      - `AgentActor object`

        An agent acting under its own identity rather than a user's.

        - `type: optional "agent_actor"`

          default: agent_actor

        - `agent_id: string`

          The agent's ID, such as "cagt_01HX...".

      - `AdminAPIKeyActor object`

        - `type: optional "admin_api_key_actor"`

          default: admin_api_key_actor

        - `admin_api_key_id: string`

        - `ip_address: string`

        - `user_agent: string`

      - `ServiceAccountActor object`

        - `type: optional "service_account_actor"`

          default: service_account_actor

        - `ip_address: string`

        - `service_account_id: string`

        - `user_agent: string`

      - `ScimDirectorySyncActor object`

        - `type: optional "scim_directory_sync_actor"`

          default: scim_directory_sync_actor

        - `directory_id: string`

        - `workos_event_id: string`

        - `idp_connection_type: optional string or null`

      - `FederatedIdentityActor object`

        A federated external workload authenticated via a verified OIDC token.

        Carries the verified issuer, subject, and audience claims from the
        presented JWT.

        - `type: optional "federated_identity_actor"`

          default: federated_identity_actor

        - `issuer: string`

        - `subject: string`

        - `audience: optional array of string`

        - `ip_address: optional string or null`

        - `user_agent: optional string or null`

      - `FederatedActor object`

        An external identity asserted by a trusted provider — a cloud-provider
        gateway or a customer-registered federation issuer — acting without an
        Anthropic-provisioned account or service account.

        - `type: optional "federated_actor"`

          default: federated_actor

        - `provider: Aws or Azure or Gcp or Oidc`

          - `Aws object`

            Asserting party: the AWS account the organization is bound to.

            - `type: optional "aws"`

              default: aws

            - `account_id: string`

            - `signed_principal: string`

              The AWS-signed ARN of the IAM principal that requested the token.

          - `Azure object`

            Asserting party: the Azure subscription the organization is bound to.

            - `type: optional "azure"`

              default: azure

            - `subscription_id: string`

          - `Gcp object`

            Asserting party: the GCP project the organization is bound to.

            - `type: optional "gcp"`

              default: gcp

            - `project_number: string`

          - `Oidc object`

            Asserting party: a customer-registered OIDC federation issuer.

            - `type: optional "oidc"`

              default: oidc

            - `issuer: optional string or null`

              The federation issuer's URL. Null when the presented credential failed verification.

        - `ip_address: optional string or null`

        - `subject: optional string or null`

          The provider's verified identifier for the caller; its form depends on the provider.

        - `user_agent: optional string or null`

      - `AttestedDeviceActor object`

        An attested mobile device authenticated via Apple App Attest.

        - `type: optional "attested_device_actor"`

          default: attested_device_actor

        - `external_client_id: string`

        - `kid_hash: string`

        - `ip_address: optional string or null`

        - `user_agent: optional string or null`

    - `managed_auth_mode: string`

      The managed-authorization mode used for the exchange: "claude" (Claude-issued auth, where Claude issues the identity assertion) or "sso" (IdP-managed auth, where the organization's identity provider issues it).

    - `mcp_server_id: string`

      The MCP server the exchange was attempted for, e.g. "mcpsrv_01Ab...".

    - `id: optional string`

      Unique identifier for the activity e.g. 'activity_abcd1234'

    - `assertion_jti: optional string or null`

      The JWT ID of the identity assertion presented to the authorization server, when one was issued, for cross-reference with the logs of the identity provider or the authorization server.

    - `authorization_server_issuer: optional string or null`

      The issuer identifier of the authorization server the exchange was attempted against.

    - `correlation_id: optional string or null`

      An opaque identifier customers can quote when contacting Anthropic support about this exchange.

    - `created_at: optional string`

      When this activity occurred.

      format: date-time

    - `error_subtype: optional string or null`

      A more specific classification of the failure, when available. For authorization-server rejections this is the OAuth error code the server returned (for example "invalid_grant"); for identity-provider rejections this is the error code the identity provider returned; for refused identity assertions, which occur with Claude-issued auth unless noted, this is a reason code: "not_org_member" (the user's membership in the organization could not be confirmed), "email_missing" (the user's account has no email address), "email_unsupported" (the user's email address has a non-ASCII character), "audience_not_pinned" (no authorization server is confirmed for the MCP server, for example because its URL was changed; see authorization_server_issuer on mcp_server_managed_auth_updated), "audience_changed" (the authorization server's issuer identifier is no longer the confirmed one), "audience_invalid" (Claude does not issue assertions for that issuer identifier, for example because it is not a plain https URL on a public host name), "audience_anthropic_host" (that issuer identifier is on a host that Anthropic controls) or "connector_on_tunnel" (managed authorization is not available at the MCP server's URL, for example because the server is reached through an MCP tunnel; this can also occur with IdP-managed auth). Values may be added over time; treat an unrecognized value as a generic failure.

    - `error_type: optional string or null`

      A short classification of why the exchange failed, when outcome is "failure". Values include "authorization_server_rejected", "authorization_server_unavailable", "identity_provider_rejected", "sso_session_invalid", "sso_connection_unsupported", "connector_scope_not_granted" and "identity_assertion_refused". The last two are refusals made before a token exchange was attempted: "connector_scope_not_granted" means the organization's role configuration grants no scopes on this connector; "identity_assertion_refused" means no identity assertion could be issued for this user and server (for example, the user's membership in the organization could not be confirmed, or the MCP server's authorization server is not the one an administrator confirmed), and is reported when access the user already had could not be renewed and, depending on the reason, when first connecting; error_subtype names the reason. Values may be added over time; treat an unrecognized value as a generic failure.

    - `mcp_server_name: optional string or null`

      The MCP server's display name at the time of the exchange, when available.

    - `organization_id: optional string or null`

      Organization ID this activity is associated with

    - `organization_uuid: optional string or null`

      Organization UUID where the activity occurred. Null when the activity is not tied to an organization (for example, login and logout events or calls to the Compliance API).

    - `outcome: optional string or null`

      Whether the token exchange succeeded ("success") or was rejected ("failure").

  - `McpServerManagedAuthUpdated object`

    An MCP server's enterprise managed authorization (auto-connect) settings were set, changed, or cleared, including when they were supplied while the server was being added or edited. Fields without a "previous_" prefix describe the settings after the change and are null when the server has no managed authorization settings afterwards; "previous_" fields describe the settings before the change and are null when the server had none before (always the case for a newly added server).

    - `type: optional "mcp_server_managed_auth_updated"`

      default: mcp_server_managed_auth_updated

    - `actor: APIActor or UserActor or UnauthenticatedUserActor or 9 more`

      - `APIActor object`

        - `type: optional "api_actor"`

          default: api_actor

        - `api_key_id: string`

        - `ip_address: string`

        - `user_agent: string`

      - `UserActor object`

        - `type: optional "user_actor"`

          default: user_actor

        - `email_address: string`

          format: email

        - `ip_address: string`

        - `user_agent: string`

        - `user_id: string`

      - `UnauthenticatedUserActor object`

        - `type: optional "unauthenticated_user_actor"`

          default: unauthenticated_user_actor

        - `ip_address: string`

        - `user_agent: string`

        - `unauthenticated_email_address: optional string or null`

          format: email

      - `AnthropicActor object`

        - `type: optional "anthropic_actor"`

          default: anthropic_actor

        - `email_address: optional string or null`

          format: email

      - `SystemActor object`

        Automated background processing performed by Anthropic systems, acting
        without a user or customer credential.

        - `type: optional "system_actor"`

          default: system_actor

        - `service: optional string or null`

          Name of the automated process that performed the action, when known.

      - `AgentActor object`

        An agent acting under its own identity rather than a user's.

        - `type: optional "agent_actor"`

          default: agent_actor

        - `agent_id: string`

          The agent's ID, such as "cagt_01HX...".

      - `AdminAPIKeyActor object`

        - `type: optional "admin_api_key_actor"`

          default: admin_api_key_actor

        - `admin_api_key_id: string`

        - `ip_address: string`

        - `user_agent: string`

      - `ServiceAccountActor object`

        - `type: optional "service_account_actor"`

          default: service_account_actor

        - `ip_address: string`

        - `service_account_id: string`

        - `user_agent: string`

      - `ScimDirectorySyncActor object`

        - `type: optional "scim_directory_sync_actor"`

          default: scim_directory_sync_actor

        - `directory_id: string`

        - `workos_event_id: string`

        - `idp_connection_type: optional string or null`

      - `FederatedIdentityActor object`

        A federated external workload authenticated via a verified OIDC token.

        Carries the verified issuer, subject, and audience claims from the
        presented JWT.

        - `type: optional "federated_identity_actor"`

          default: federated_identity_actor

        - `issuer: string`

        - `subject: string`

        - `audience: optional array of string`

        - `ip_address: optional string or null`

        - `user_agent: optional string or null`

      - `FederatedActor object`

        An external identity asserted by a trusted provider — a cloud-provider
        gateway or a customer-registered federation issuer — acting without an
        Anthropic-provisioned account or service account.

        - `type: optional "federated_actor"`

          default: federated_actor

        - `provider: Aws or Azure or Gcp or Oidc`

          - `Aws object`

            Asserting party: the AWS account the organization is bound to.

            - `type: optional "aws"`

              default: aws

            - `account_id: string`

            - `signed_principal: string`

              The AWS-signed ARN of the IAM principal that requested the token.

          - `Azure object`

            Asserting party: the Azure subscription the organization is bound to.

            - `type: optional "azure"`

              default: azure

            - `subscription_id: string`

          - `Gcp object`

            Asserting party: the GCP project the organization is bound to.

            - `type: optional "gcp"`

              default: gcp

            - `project_number: string`

          - `Oidc object`

            Asserting party: a customer-registered OIDC federation issuer.

            - `type: optional "oidc"`

              default: oidc

            - `issuer: optional string or null`

              The federation issuer's URL. Null when the presented credential failed verification.

        - `ip_address: optional string or null`

        - `subject: optional string or null`

          The provider's verified identifier for the caller; its form depends on the provider.

        - `user_agent: optional string or null`

      - `AttestedDeviceActor object`

        An attested mobile device authenticated via Apple App Attest.

        - `type: optional "attested_device_actor"`

          default: attested_device_actor

        - `external_client_id: string`

        - `kid_hash: string`

        - `ip_address: optional string or null`

        - `user_agent: optional string or null`

    - `mcp_server_id: string`

      Tagged ID of the MCP server

    - `mcp_server_name: string`

      Display name of the MCP server

    - `id: optional string`

      Unique identifier for the activity e.g. 'activity_abcd1234'

    - `allowed_scopes: optional string or null`

      The OAuth scopes managed authorization may request for the server after the change, as a space-delimited list. Null when no scope restriction is configured (or the server has no managed authorization settings); an empty string when the restriction permits no scopes.

    - `authorization_server_issuer: optional string or null`

      The issuer identifier of the authorization server an administrator has confirmed for the server's managed authorization, after the change. Used with Claude-issued auth (managed_auth_mode "claude"), where identity assertions for the server are issued only to this authorization server. Null when none is confirmed: always in other modes, and with Claude-issued auth, for example, after the server's URL changes, until an administrator confirms one again.

    - `built_in_roles_included: optional boolean or null`

      Whether, after the change, managed authorization extends to members who hold one of the organization's built-in roles (such as User, Admin, or Owner) rather than a custom role, in addition to members whose custom role grants it. This describes whom managed authorization reaches and is reported on every change, independent of how built-in role access is configured.

    - `created_at: optional string`

      When this activity occurred.

      format: date-time

    - `individual_auth_enabled: optional boolean or null`

      Whether members may authorize the server individually, through their own sign-in and consent, after the change.

    - `managed_auth_enabled: optional boolean or null`

      Whether managed authorization is enabled for the server after the change, so that members whose role permits it are authorized with an identity assertion issued on their behalf; managed_auth_mode says who issues it.

    - `managed_auth_mode: optional string or null`

      The managed-authorization mode after the change: who issues the identity assertion presented on members' behalf. "claude" (Claude-issued auth) means Claude; "sso" (IdP-managed auth) means the organization's identity provider. Recorded whenever managed authorization settings exist, whether or not managed authorization is enabled; null when the server has no managed authorization settings after the change.

    - `mcp_server_url: optional string or null`

      Origin (scheme, host and port, the default port omitted) of the MCP server at the time of the change; the path is never included. Null when not available, and on activities recorded before this field was limited to the origin.

    - `organization_id: optional string or null`

      Organization ID this activity is associated with

    - `organization_uuid: optional string or null`

      Organization UUID where the activity occurred. Null when the activity is not tied to an organization (for example, login and logout events or calls to the Compliance API).

    - `partner_tenant_id: optional string or null`

      The organization's tenant ID at the connected service behind the MCP server, as set by an administrator in the Tenant ID field of the server's managed authorization setup, after the change. Used with Claude-issued auth (managed_auth_mode "claude"), where it is included in identity assertions so the connected service can route them to the organization's tenant. Null when none is set, which is always the case in other modes.

    - `previous_allowed_scopes: optional string or null`

      The OAuth scope restriction before the change, as a space-delimited list; null when no scope restriction was configured.

    - `previous_authorization_server_issuer: optional string or null`

      The confirmed authorization server issuer before the change; null when none was confirmed.

    - `previous_built_in_roles_included: optional boolean or null`

      Whether managed authorization extended to members holding one of the organization's built-in roles before the change.

    - `previous_individual_auth_enabled: optional boolean or null`

      Whether members could authorize the server individually before the change.

    - `previous_managed_auth_enabled: optional boolean or null`

      Whether managed authorization was enabled for the server before the change.

    - `previous_partner_tenant_id: optional string or null`

      The tenant ID at the connected service before the change; null when none was set.

  - `McpServerUpdated object`

    An MCP server's configuration was updated.

    - `type: optional "mcp_server_updated"`

      default: mcp_server_updated

    - `actor: APIActor or UserActor or UnauthenticatedUserActor or 9 more`

      - `APIActor object`

        - `type: optional "api_actor"`

          default: api_actor

        - `api_key_id: string`

        - `ip_address: string`

        - `user_agent: string`

      - `UserActor object`

        - `type: optional "user_actor"`

          default: user_actor

        - `email_address: string`

          format: email

        - `ip_address: string`

        - `user_agent: string`

        - `user_id: string`

      - `UnauthenticatedUserActor object`

        - `type: optional "unauthenticated_user_actor"`

          default: unauthenticated_user_actor

        - `ip_address: string`

        - `user_agent: string`

        - `unauthenticated_email_address: optional string or null`

          format: email

      - `AnthropicActor object`

        - `type: optional "anthropic_actor"`

          default: anthropic_actor

        - `email_address: optional string or null`

          format: email

      - `SystemActor object`

        Automated background processing performed by Anthropic systems, acting
        without a user or customer credential.

        - `type: optional "system_actor"`

          default: system_actor

        - `service: optional string or null`

          Name of the automated process that performed the action, when known.

      - `AgentActor object`

        An agent acting under its own identity rather than a user's.

        - `type: optional "agent_actor"`

          default: agent_actor

        - `agent_id: string`

          The agent's ID, such as "cagt_01HX...".

      - `AdminAPIKeyActor object`

        - `type: optional "admin_api_key_actor"`

          default: admin_api_key_actor

        - `admin_api_key_id: string`

        - `ip_address: string`

        - `user_agent: string`

      - `ServiceAccountActor object`

        - `type: optional "service_account_actor"`

          default: service_account_actor

        - `ip_address: string`

        - `service_account_id: string`

        - `user_agent: string`

      - `ScimDirectorySyncActor object`

        - `type: optional "scim_directory_sync_actor"`

          default: scim_directory_sync_actor

        - `directory_id: string`

        - `workos_event_id: string`

        - `idp_connection_type: optional string or null`

      - `FederatedIdentityActor object`

        A federated external workload authenticated via a verified OIDC token.

        Carries the verified issuer, subject, and audience claims from the
        presented JWT.

        - `type: optional "federated_identity_actor"`

          default: federated_identity_actor

        - `issuer: string`

        - `subject: string`

        - `audience: optional array of string`

        - `ip_address: optional string or null`

        - `user_agent: optional string or null`

      - `FederatedActor object`

        An external identity asserted by a trusted provider — a cloud-provider
        gateway or a customer-registered federation issuer — acting without an
        Anthropic-provisioned account or service account.

        - `type: optional "federated_actor"`

          default: federated_actor

        - `provider: Aws or Azure or Gcp or Oidc`

          - `Aws object`

            Asserting party: the AWS account the organization is bound to.

            - `type: optional "aws"`

              default: aws

            - `account_id: string`

            - `signed_principal: string`

              The AWS-signed ARN of the IAM principal that requested the token.

          - `Azure object`

            Asserting party: the Azure subscription the organization is bound to.

            - `type: optional "azure"`

              default: azure

            - `subscription_id: string`

          - `Gcp object`

            Asserting party: the GCP project the organization is bound to.

            - `type: optional "gcp"`

              default: gcp

            - `project_number: string`

          - `Oidc object`

            Asserting party: a customer-registered OIDC federation issuer.

            - `type: optional "oidc"`

              default: oidc

            - `issuer: optional string or null`

              The federation issuer's URL. Null when the presented credential failed verification.

        - `ip_address: optional string or null`

        - `subject: optional string or null`

          The provider's verified identifier for the caller; its form depends on the provider.

        - `user_agent: optional string or null`

      - `AttestedDeviceActor object`

        An attested mobile device authenticated via Apple App Attest.

        - `type: optional "attested_device_actor"`

          default: attested_device_actor

        - `external_client_id: string`

        - `kid_hash: string`

        - `ip_address: optional string or null`

        - `user_agent: optional string or null`

    - `mcp_server_id: string`

      Tagged ID of the MCP server

    - `mcp_server_name: string`

      Display name of the MCP server

    - `id: optional string`

      Unique identifier for the activity e.g. 'activity_abcd1234'

    - `attestations: optional array of object`

      Legal attestations given with this change, such as "safe_for_phi"; empty when the request carried none.

      - `type: string`

        Attestation type, such as "safe_for_phi" (acceptance of the HIPAA notice shown for the change).

      - `content_hash: string`

        Digest of the legal text that was accepted, identifying its version, as the actor's client reported it (not verified against a known document).

    - `created_at: optional string`

      When this activity occurred.

      format: date-time

    - `organization_id: optional string or null`

      Organization ID this activity is associated with

    - `organization_uuid: optional string or null`

      Organization UUID where the activity occurred. Null when the activity is not tied to an organization (for example, login and logout events or calls to the Compliance API).

  - `McpToolPolicyUpdated object`

    The permission restriction for an MCP tool was set or cleared.

    - `type: optional "mcp_tool_policy_updated"`

      default: mcp_tool_policy_updated

    - `actor: APIActor or UserActor or UnauthenticatedUserActor or 9 more`

      - `APIActor object`

        - `type: optional "api_actor"`

          default: api_actor

        - `api_key_id: string`

        - `ip_address: string`

        - `user_agent: string`

      - `UserActor object`

        - `type: optional "user_actor"`

          default: user_actor

        - `email_address: string`

          format: email

        - `ip_address: string`

        - `user_agent: string`

        - `user_id: string`

      - `UnauthenticatedUserActor object`

        - `type: optional "unauthenticated_user_actor"`

          default: unauthenticated_user_actor

        - `ip_address: string`

        - `user_agent: string`

        - `unauthenticated_email_address: optional string or null`

          format: email

      - `AnthropicActor object`

        - `type: optional "anthropic_actor"`

          default: anthropic_actor

        - `email_address: optional string or null`

          format: email

      - `SystemActor object`

        Automated background processing performed by Anthropic systems, acting
        without a user or customer credential.

        - `type: optional "system_actor"`

          default: system_actor

        - `service: optional string or null`

          Name of the automated process that performed the action, when known.

      - `AgentActor object`

        An agent acting under its own identity rather than a user's.

        - `type: optional "agent_actor"`

          default: agent_actor

        - `agent_id: string`

          The agent's ID, such as "cagt_01HX...".

      - `AdminAPIKeyActor object`

        - `type: optional "admin_api_key_actor"`

          default: admin_api_key_actor

        - `admin_api_key_id: string`

        - `ip_address: string`

        - `user_agent: string`

      - `ServiceAccountActor object`

        - `type: optional "service_account_actor"`

          default: service_account_actor

        - `ip_address: string`

        - `service_account_id: string`

        - `user_agent: string`

      - `ScimDirectorySyncActor object`

        - `type: optional "scim_directory_sync_actor"`

          default: scim_directory_sync_actor

        - `directory_id: string`

        - `workos_event_id: string`

        - `idp_connection_type: optional string or null`

      - `FederatedIdentityActor object`

        A federated external workload authenticated via a verified OIDC token.

        Carries the verified issuer, subject, and audience claims from the
        presented JWT.

        - `type: optional "federated_identity_actor"`

          default: federated_identity_actor

        - `issuer: string`

        - `subject: string`

        - `audience: optional array of string`

        - `ip_address: optional string or null`

        - `user_agent: optional string or null`

      - `FederatedActor object`

        An external identity asserted by a trusted provider — a cloud-provider
        gateway or a customer-registered federation issuer — acting without an
        Anthropic-provisioned account or service account.

        - `type: optional "federated_actor"`

          default: federated_actor

        - `provider: Aws or Azure or Gcp or Oidc`

          - `Aws object`

            Asserting party: the AWS account the organization is bound to.

            - `type: optional "aws"`

              default: aws

            - `account_id: string`

            - `signed_principal: string`

              The AWS-signed ARN of the IAM principal that requested the token.

          - `Azure object`

            Asserting party: the Azure subscription the organization is bound to.

            - `type: optional "azure"`

              default: azure

            - `subscription_id: string`

          - `Gcp object`

            Asserting party: the GCP project the organization is bound to.

            - `type: optional "gcp"`

              default: gcp

            - `project_number: string`

          - `Oidc object`

            Asserting party: a customer-registered OIDC federation issuer.

            - `type: optional "oidc"`

              default: oidc

            - `issuer: optional string or null`

              The federation issuer's URL. Null when the presented credential failed verification.

        - `ip_address: optional string or null`

        - `subject: optional string or null`

          The provider's verified identifier for the caller; its form depends on the provider.

        - `user_agent: optional string or null`

      - `AttestedDeviceActor object`

        An attested mobile device authenticated via Apple App Attest.

        - `type: optional "attested_device_actor"`

          default: attested_device_actor

        - `external_client_id: string`

        - `kid_hash: string`

        - `ip_address: optional string or null`

        - `user_agent: optional string or null`

    - `mcp_server_id: string`

      Tagged ID of the MCP server

    - `mcp_server_name: string`

      Display name of the MCP server

    - `tool_name: string`

      Tool name (or '*' for the MCP-server-wide default)

    - `id: optional string`

      Unique identifier for the activity e.g. 'activity_abcd1234'

    - `action: optional "reenabled" or "unspecified" or null`

      "reenabled" when the change lifted the organization-wide block on the server (the block a HIPAA configuration places); unset for any other restriction change.

      - `"reenabled"`

      - `"unspecified"`

    - `attestations: optional array of object`

      Legal attestations given with this change, such as "safe_for_phi"; empty when the request carried none (a server that already carries one is not asked again).

      - `type: string`

        Attestation type, such as "safe_for_phi" (acceptance of the HIPAA notice shown for the change).

      - `content_hash: string`

        Digest of the legal text that was accepted, identifying its version, as the actor's client reported it (not verified against a known document).

    - `created_at: optional string`

      When this activity occurred.

      format: date-time

    - `max_permission: optional string or null`

      New max_permission value ('allow' | 'ask' | 'blocked'), or null when cleared

    - `organization_id: optional string or null`

      Organization ID this activity is associated with

    - `organization_uuid: optional string or null`

      Organization UUID where the activity occurred. Null when the activity is not tied to an organization (for example, login and logout events or calls to the Compliance API).

  - `MeetingAssistantAccessFailed object`

    A request to start or stop the Claude Meetings assistant was refused.

    - `type: optional "meeting_assistant_access_failed"`

      default: meeting_assistant_access_failed

    - `actor: APIActor or UserActor or UnauthenticatedUserActor or 9 more`

      - `APIActor object`

        - `type: optional "api_actor"`

          default: api_actor

        - `api_key_id: string`

        - `ip_address: string`

        - `user_agent: string`

      - `UserActor object`

        - `type: optional "user_actor"`

          default: user_actor

        - `email_address: string`

          format: email

        - `ip_address: string`

        - `user_agent: string`

        - `user_id: string`

      - `UnauthenticatedUserActor object`

        - `type: optional "unauthenticated_user_actor"`

          default: unauthenticated_user_actor

        - `ip_address: string`

        - `user_agent: string`

        - `unauthenticated_email_address: optional string or null`

          format: email

      - `AnthropicActor object`

        - `type: optional "anthropic_actor"`

          default: anthropic_actor

        - `email_address: optional string or null`

          format: email

      - `SystemActor object`

        Automated background processing performed by Anthropic systems, acting
        without a user or customer credential.

        - `type: optional "system_actor"`

          default: system_actor

        - `service: optional string or null`

          Name of the automated process that performed the action, when known.

      - `AgentActor object`

        An agent acting under its own identity rather than a user's.

        - `type: optional "agent_actor"`

          default: agent_actor

        - `agent_id: string`

          The agent's ID, such as "cagt_01HX...".

      - `AdminAPIKeyActor object`

        - `type: optional "admin_api_key_actor"`

          default: admin_api_key_actor

        - `admin_api_key_id: string`

        - `ip_address: string`

        - `user_agent: string`

      - `ServiceAccountActor object`

        - `type: optional "service_account_actor"`

          default: service_account_actor

        - `ip_address: string`

        - `service_account_id: string`

        - `user_agent: string`

      - `ScimDirectorySyncActor object`

        - `type: optional "scim_directory_sync_actor"`

          default: scim_directory_sync_actor

        - `directory_id: string`

        - `workos_event_id: string`

        - `idp_connection_type: optional string or null`

      - `FederatedIdentityActor object`

        A federated external workload authenticated via a verified OIDC token.

        Carries the verified issuer, subject, and audience claims from the
        presented JWT.

        - `type: optional "federated_identity_actor"`

          default: federated_identity_actor

        - `issuer: string`

        - `subject: string`

        - `audience: optional array of string`

        - `ip_address: optional string or null`

        - `user_agent: optional string or null`

      - `FederatedActor object`

        An external identity asserted by a trusted provider — a cloud-provider
        gateway or a customer-registered federation issuer — acting without an
        Anthropic-provisioned account or service account.

        - `type: optional "federated_actor"`

          default: federated_actor

        - `provider: Aws or Azure or Gcp or Oidc`

          - `Aws object`

            Asserting party: the AWS account the organization is bound to.

            - `type: optional "aws"`

              default: aws

            - `account_id: string`

            - `signed_principal: string`

              The AWS-signed ARN of the IAM principal that requested the token.

          - `Azure object`

            Asserting party: the Azure subscription the organization is bound to.

            - `type: optional "azure"`

              default: azure

            - `subscription_id: string`

          - `Gcp object`

            Asserting party: the GCP project the organization is bound to.

            - `type: optional "gcp"`

              default: gcp

            - `project_number: string`

          - `Oidc object`

            Asserting party: a customer-registered OIDC federation issuer.

            - `type: optional "oidc"`

              default: oidc

            - `issuer: optional string or null`

              The federation issuer's URL. Null when the presented credential failed verification.

        - `ip_address: optional string or null`

        - `subject: optional string or null`

          The provider's verified identifier for the caller; its form depends on the provider.

        - `user_agent: optional string or null`

      - `AttestedDeviceActor object`

        An attested mobile device authenticated via Apple App Attest.

        - `type: optional "attested_device_actor"`

          default: attested_device_actor

        - `external_client_id: string`

        - `kid_hash: string`

        - `ip_address: optional string or null`

        - `user_agent: optional string or null`

    - `reason: "external_attendees" or "feature_disabled" or "not_authorized" or 3 more`

      Why the request was refused.

      - `"external_attendees"`

      - `"feature_disabled"`

      - `"not_authorized"`

      - `"restricted_org"`

      - `"unspecified"`

      - `"unverifiable"`

    - `id: optional string`

      Unique identifier for the activity e.g. 'activity_abcd1234'

    - `created_at: optional string`

      When this activity occurred.

      format: date-time

    - `organization_id: optional string or null`

      Organization ID this activity is associated with

    - `organization_uuid: optional string or null`

      Organization UUID where the activity occurred. Null when the activity is not tied to an organization (for example, login and logout events or calls to the Compliance API).

  - `MeetingAssistantStarted object`

    The Claude Meetings assistant was started for a meeting on a member's behalf, to join as a separate participant and write its notes to a Claude project.

    - `type: optional "meeting_assistant_started"`

      default: meeting_assistant_started

    - `actor: APIActor or UserActor or UnauthenticatedUserActor or 9 more`

      - `APIActor object`

        - `type: optional "api_actor"`

          default: api_actor

        - `api_key_id: string`

        - `ip_address: string`

        - `user_agent: string`

      - `UserActor object`

        - `type: optional "user_actor"`

          default: user_actor

        - `email_address: string`

          format: email

        - `ip_address: string`

        - `user_agent: string`

        - `user_id: string`

      - `UnauthenticatedUserActor object`

        - `type: optional "unauthenticated_user_actor"`

          default: unauthenticated_user_actor

        - `ip_address: string`

        - `user_agent: string`

        - `unauthenticated_email_address: optional string or null`

          format: email

      - `AnthropicActor object`

        - `type: optional "anthropic_actor"`

          default: anthropic_actor

        - `email_address: optional string or null`

          format: email

      - `SystemActor object`

        Automated background processing performed by Anthropic systems, acting
        without a user or customer credential.

        - `type: optional "system_actor"`

          default: system_actor

        - `service: optional string or null`

          Name of the automated process that performed the action, when known.

      - `AgentActor object`

        An agent acting under its own identity rather than a user's.

        - `type: optional "agent_actor"`

          default: agent_actor

        - `agent_id: string`

          The agent's ID, such as "cagt_01HX...".

      - `AdminAPIKeyActor object`

        - `type: optional "admin_api_key_actor"`

          default: admin_api_key_actor

        - `admin_api_key_id: string`

        - `ip_address: string`

        - `user_agent: string`

      - `ServiceAccountActor object`

        - `type: optional "service_account_actor"`

          default: service_account_actor

        - `ip_address: string`

        - `service_account_id: string`

        - `user_agent: string`

      - `ScimDirectorySyncActor object`

        - `type: optional "scim_directory_sync_actor"`

          default: scim_directory_sync_actor

        - `directory_id: string`

        - `workos_event_id: string`

        - `idp_connection_type: optional string or null`

      - `FederatedIdentityActor object`

        A federated external workload authenticated via a verified OIDC token.

        Carries the verified issuer, subject, and audience claims from the
        presented JWT.

        - `type: optional "federated_identity_actor"`

          default: federated_identity_actor

        - `issuer: string`

        - `subject: string`

        - `audience: optional array of string`

        - `ip_address: optional string or null`

        - `user_agent: optional string or null`

      - `FederatedActor object`

        An external identity asserted by a trusted provider — a cloud-provider
        gateway or a customer-registered federation issuer — acting without an
        Anthropic-provisioned account or service account.

        - `type: optional "federated_actor"`

          default: federated_actor

        - `provider: Aws or Azure or Gcp or Oidc`

          - `Aws object`

            Asserting party: the AWS account the organization is bound to.

            - `type: optional "aws"`

              default: aws

            - `account_id: string`

            - `signed_principal: string`

              The AWS-signed ARN of the IAM principal that requested the token.

          - `Azure object`

            Asserting party: the Azure subscription the organization is bound to.

            - `type: optional "azure"`

              default: azure

            - `subscription_id: string`

          - `Gcp object`

            Asserting party: the GCP project the organization is bound to.

            - `type: optional "gcp"`

              default: gcp

            - `project_number: string`

          - `Oidc object`

            Asserting party: a customer-registered OIDC federation issuer.

            - `type: optional "oidc"`

              default: oidc

            - `issuer: optional string or null`

              The federation issuer's URL. Null when the presented credential failed verification.

        - `ip_address: optional string or null`

        - `subject: optional string or null`

          The provider's verified identifier for the caller; its form depends on the provider.

        - `user_agent: optional string or null`

      - `AttestedDeviceActor object`

        An attested mobile device authenticated via Apple App Attest.

        - `type: optional "attested_device_actor"`

          default: attested_device_actor

        - `external_client_id: string`

        - `kid_hash: string`

        - `ip_address: optional string or null`

        - `user_agent: optional string or null`

    - `attested_internal: boolean`

      Whether the member's app stated that everyone in the meeting belongs to the organization: the member confirmed it, or the app checked the invitation. Always false for `scheduled` starts and for starts the app sent by itself.

    - `invite_audience: "has_external" or "not_checked" or "unknown" or 2 more`

      What the calendar invitation said about who was invited: `verified_internal`, `has_external`, `unknown` or `not_checked`.

      - `"has_external"`

      - `"not_checked"`

      - `"unknown"`

      - `"unspecified"`

      - `"verified_internal"`

    - `meeting_assistant_id: string`

      Tagged ID of this run of the meeting assistant, e.g. "mtas_01HX...".

    - `start_path: "scheduled" or "session" or "unspecified"`

      How the assistant was asked to join: `session` (sent from the member's own app) or `scheduled` (joined from the member's calendar).

      - `"scheduled"`

      - `"session"`

      - `"unspecified"`

    - `id: optional string`

      Unique identifier for the activity e.g. 'activity_abcd1234'

    - `claude_project_id: optional string or null`

      Tagged ID of the Claude project the meeting's notes are written to, e.g. "claude_proj_01HX..."; absent when the start failed before the assistant was tied to a project.

    - `created_at: optional string`

      When this activity occurred.

      format: date-time

    - `meeting_digest: optional string or null`

      Keyed hash of the meeting's code or ID: the same on every record of this organization that carries it, for that code or ID. This record does not carry the meeting link.

    - `organization_id: optional string or null`

      Organization ID this activity is associated with

    - `organization_uuid: optional string or null`

      Organization UUID where the activity occurred. Null when the activity is not tied to an organization (for example, login and logout events or calls to the Compliance API).

  - `MeetingAssistantStopped object`

    The Claude Meetings assistant was stopped by a member or by the service.

    - `type: optional "meeting_assistant_stopped"`

      default: meeting_assistant_stopped

    - `actor: APIActor or UserActor or UnauthenticatedUserActor or 9 more`

      - `APIActor object`

        - `type: optional "api_actor"`

          default: api_actor

        - `api_key_id: string`

        - `ip_address: string`

        - `user_agent: string`

      - `UserActor object`

        - `type: optional "user_actor"`

          default: user_actor

        - `email_address: string`

          format: email

        - `ip_address: string`

        - `user_agent: string`

        - `user_id: string`

      - `UnauthenticatedUserActor object`

        - `type: optional "unauthenticated_user_actor"`

          default: unauthenticated_user_actor

        - `ip_address: string`

        - `user_agent: string`

        - `unauthenticated_email_address: optional string or null`

          format: email

      - `AnthropicActor object`

        - `type: optional "anthropic_actor"`

          default: anthropic_actor

        - `email_address: optional string or null`

          format: email

      - `SystemActor object`

        Automated background processing performed by Anthropic systems, acting
        without a user or customer credential.

        - `type: optional "system_actor"`

          default: system_actor

        - `service: optional string or null`

          Name of the automated process that performed the action, when known.

      - `AgentActor object`

        An agent acting under its own identity rather than a user's.

        - `type: optional "agent_actor"`

          default: agent_actor

        - `agent_id: string`

          The agent's ID, such as "cagt_01HX...".

      - `AdminAPIKeyActor object`

        - `type: optional "admin_api_key_actor"`

          default: admin_api_key_actor

        - `admin_api_key_id: string`

        - `ip_address: string`

        - `user_agent: string`

      - `ServiceAccountActor object`

        - `type: optional "service_account_actor"`

          default: service_account_actor

        - `ip_address: string`

        - `service_account_id: string`

        - `user_agent: string`

      - `ScimDirectorySyncActor object`

        - `type: optional "scim_directory_sync_actor"`

          default: scim_directory_sync_actor

        - `directory_id: string`

        - `workos_event_id: string`

        - `idp_connection_type: optional string or null`

      - `FederatedIdentityActor object`

        A federated external workload authenticated via a verified OIDC token.

        Carries the verified issuer, subject, and audience claims from the
        presented JWT.

        - `type: optional "federated_identity_actor"`

          default: federated_identity_actor

        - `issuer: string`

        - `subject: string`

        - `audience: optional array of string`

        - `ip_address: optional string or null`

        - `user_agent: optional string or null`

      - `FederatedActor object`

        An external identity asserted by a trusted provider — a cloud-provider
        gateway or a customer-registered federation issuer — acting without an
        Anthropic-provisioned account or service account.

        - `type: optional "federated_actor"`

          default: federated_actor

        - `provider: Aws or Azure or Gcp or Oidc`

          - `Aws object`

            Asserting party: the AWS account the organization is bound to.

            - `type: optional "aws"`

              default: aws

            - `account_id: string`

            - `signed_principal: string`

              The AWS-signed ARN of the IAM principal that requested the token.

          - `Azure object`

            Asserting party: the Azure subscription the organization is bound to.

            - `type: optional "azure"`

              default: azure

            - `subscription_id: string`

          - `Gcp object`

            Asserting party: the GCP project the organization is bound to.

            - `type: optional "gcp"`

              default: gcp

            - `project_number: string`

          - `Oidc object`

            Asserting party: a customer-registered OIDC federation issuer.

            - `type: optional "oidc"`

              default: oidc

            - `issuer: optional string or null`

              The federation issuer's URL. Null when the presented credential failed verification.

        - `ip_address: optional string or null`

        - `subject: optional string or null`

          The provider's verified identifier for the caller; its form depends on the provider.

        - `user_agent: optional string or null`

      - `AttestedDeviceActor object`

        An attested mobile device authenticated via Apple App Attest.

        - `type: optional "attested_device_actor"`

          default: attested_device_actor

        - `external_client_id: string`

        - `kid_hash: string`

        - `ip_address: optional string or null`

        - `user_agent: optional string or null`

    - `meeting_assistant_id: string`

      Tagged ID of the run of the meeting assistant that was stopped, e.g. "mtas_01HX...".

    - `id: optional string`

      Unique identifier for the activity e.g. 'activity_abcd1234'

    - `cause: optional "asked_to_leave" or "participants_not_verified" or "service_ended" or "unspecified" or null`

      Why the service stopped the assistant: `asked_to_leave` when someone in the call asked it to leave, `participants_not_verified` when it found someone outside the organization or could not read the participant list, `service_ended` for its other reasons, or `unspecified` for a reason that has no published value yet; absent when a member stopped it from the app.

      - `"asked_to_leave"`

      - `"participants_not_verified"`

      - `"service_ended"`

      - `"unspecified"`

    - `claude_project_id: optional string or null`

      Tagged ID of the Claude project the meeting's notes are written to, e.g. "claude_proj_01HX..."; absent when the assistant had not yet been tied to a project.

    - `created_at: optional string`

      When this activity occurred.

      format: date-time

    - `meeting_digest: optional string or null`

      Keyed hash of the meeting's code or ID, as on meeting_assistant_started.

    - `organization_id: optional string or null`

      Organization ID this activity is associated with

    - `organization_uuid: optional string or null`

      Organization UUID where the activity occurred. Null when the activity is not tied to an organization (for example, login and logout events or calls to the Compliance API).

  - `MeetingAssistantUpdated object`

    The Claude Meetings assistant joined a meeting, did not join it or left it, was asked to pause or resume, or was told whether to treat an external guest as a colleague in the meeting.

    - `type: optional "meeting_assistant_updated"`

      default: meeting_assistant_updated

    - `action: "ended" or "guest_trust_removed" or "guest_trusted" or 5 more`

      What changed: `joined`, `join_failed`, `ended`, `paused`, `resumed`, `guest_trusted` or `guest_trust_removed`. `paused` and `resumed` record the request, which may not take effect; the actor of `paused` is the system when someone in the meeting asked the assistant itself to pause.

      - `"ended"`

      - `"guest_trust_removed"`

      - `"guest_trusted"`

      - `"join_failed"`

      - `"joined"`

      - `"paused"`

      - `"resumed"`

      - `"unspecified"`

    - `actor: APIActor or UserActor or UnauthenticatedUserActor or 9 more`

      - `APIActor object`

        - `type: optional "api_actor"`

          default: api_actor

        - `api_key_id: string`

        - `ip_address: string`

        - `user_agent: string`

      - `UserActor object`

        - `type: optional "user_actor"`

          default: user_actor

        - `email_address: string`

          format: email

        - `ip_address: string`

        - `user_agent: string`

        - `user_id: string`

      - `UnauthenticatedUserActor object`

        - `type: optional "unauthenticated_user_actor"`

          default: unauthenticated_user_actor

        - `ip_address: string`

        - `user_agent: string`

        - `unauthenticated_email_address: optional string or null`

          format: email

      - `AnthropicActor object`

        - `type: optional "anthropic_actor"`

          default: anthropic_actor

        - `email_address: optional string or null`

          format: email

      - `SystemActor object`

        Automated background processing performed by Anthropic systems, acting
        without a user or customer credential.

        - `type: optional "system_actor"`

          default: system_actor

        - `service: optional string or null`

          Name of the automated process that performed the action, when known.

      - `AgentActor object`

        An agent acting under its own identity rather than a user's.

        - `type: optional "agent_actor"`

          default: agent_actor

        - `agent_id: string`

          The agent's ID, such as "cagt_01HX...".

      - `AdminAPIKeyActor object`

        - `type: optional "admin_api_key_actor"`

          default: admin_api_key_actor

        - `admin_api_key_id: string`

        - `ip_address: string`

        - `user_agent: string`

      - `ServiceAccountActor object`

        - `type: optional "service_account_actor"`

          default: service_account_actor

        - `ip_address: string`

        - `service_account_id: string`

        - `user_agent: string`

      - `ScimDirectorySyncActor object`

        - `type: optional "scim_directory_sync_actor"`

          default: scim_directory_sync_actor

        - `directory_id: string`

        - `workos_event_id: string`

        - `idp_connection_type: optional string or null`

      - `FederatedIdentityActor object`

        A federated external workload authenticated via a verified OIDC token.

        Carries the verified issuer, subject, and audience claims from the
        presented JWT.

        - `type: optional "federated_identity_actor"`

          default: federated_identity_actor

        - `issuer: string`

        - `subject: string`

        - `audience: optional array of string`

        - `ip_address: optional string or null`

        - `user_agent: optional string or null`

      - `FederatedActor object`

        An external identity asserted by a trusted provider — a cloud-provider
        gateway or a customer-registered federation issuer — acting without an
        Anthropic-provisioned account or service account.

        - `type: optional "federated_actor"`

          default: federated_actor

        - `provider: Aws or Azure or Gcp or Oidc`

          - `Aws object`

            Asserting party: the AWS account the organization is bound to.

            - `type: optional "aws"`

              default: aws

            - `account_id: string`

            - `signed_principal: string`

              The AWS-signed ARN of the IAM principal that requested the token.

          - `Azure object`

            Asserting party: the Azure subscription the organization is bound to.

            - `type: optional "azure"`

              default: azure

            - `subscription_id: string`

          - `Gcp object`

            Asserting party: the GCP project the organization is bound to.

            - `type: optional "gcp"`

              default: gcp

            - `project_number: string`

          - `Oidc object`

            Asserting party: a customer-registered OIDC federation issuer.

            - `type: optional "oidc"`

              default: oidc

            - `issuer: optional string or null`

              The federation issuer's URL. Null when the presented credential failed verification.

        - `ip_address: optional string or null`

        - `subject: optional string or null`

          The provider's verified identifier for the caller; its form depends on the provider.

        - `user_agent: optional string or null`

      - `AttestedDeviceActor object`

        An attested mobile device authenticated via Apple App Attest.

        - `type: optional "attested_device_actor"`

          default: attested_device_actor

        - `external_client_id: string`

        - `kid_hash: string`

        - `ip_address: optional string or null`

        - `user_agent: optional string or null`

    - `meeting_assistant_id: string`

      Tagged ID of this run of the meeting assistant, e.g. "mtas_01HX...".

    - `id: optional string`

      Unique identifier for the activity e.g. 'activity_abcd1234'

    - `claude_project_id: optional string or null`

      Tagged ID of the Claude project the meeting's notes are written to, e.g. "claude_proj_01HX..."; absent when the assistant was not tied to a project.

    - `created_at: optional string`

      When this activity occurred.

      format: date-time

    - `join_failure_reason: optional "assistant_error" or "audio_check_failed" or "not_admitted" or 4 more or null`

      Why the assistant did not join; set only when `action` is `join_failed`.

      - `"assistant_error"`

      - `"audio_check_failed"`

      - `"not_admitted"`

      - `"stopped_before_join"`

      - `"unspecified"`

      - `"verification_challenge"`

      - `"wrong_account"`

    - `leave_cause: optional "asked_to_leave" or "meeting_ended" or "meeting_idle" or 6 more or null`

      Why the assistant left; set only when `action` is `ended`.

      - `"asked_to_leave"`

      - `"meeting_ended"`

      - `"meeting_idle"`

      - `"notice_not_posted"`

      - `"participants_not_verified"`

      - `"removed_by_host"`

      - `"service_ended"`

      - `"stop_requested"`

      - `"unspecified"`

    - `meeting_digest: optional string or null`

      Keyed hash of the meeting's code or ID, as on meeting_assistant_started.

    - `organization_id: optional string or null`

      Organization ID this activity is associated with

    - `organization_uuid: optional string or null`

      Organization UUID where the activity occurred. Null when the activity is not tied to an organization (for example, login and logout events or calls to the Compliance API).

    - `trusted_guest_id: optional string or null`

      Tagged ID of the guest, as on meeting_trusted_guest_added; set only when `action` is `guest_trusted` or `guest_trust_removed`, and absent for a guest who has no lasting ID, such as someone who joined by phone.

  - `MeetingNotesDistributed object`

    The Claude Meetings assistant's notes of a meeting were distributed after the meeting, or could not be.

    - `type: optional "meeting_notes_distributed"`

      default: meeting_notes_distributed

    - `actor: APIActor or UserActor or UnauthenticatedUserActor or 9 more`

      - `APIActor object`

        - `type: optional "api_actor"`

          default: api_actor

        - `api_key_id: string`

        - `ip_address: string`

        - `user_agent: string`

      - `UserActor object`

        - `type: optional "user_actor"`

          default: user_actor

        - `email_address: string`

          format: email

        - `ip_address: string`

        - `user_agent: string`

        - `user_id: string`

      - `UnauthenticatedUserActor object`

        - `type: optional "unauthenticated_user_actor"`

          default: unauthenticated_user_actor

        - `ip_address: string`

        - `user_agent: string`

        - `unauthenticated_email_address: optional string or null`

          format: email

      - `AnthropicActor object`

        - `type: optional "anthropic_actor"`

          default: anthropic_actor

        - `email_address: optional string or null`

          format: email

      - `SystemActor object`

        Automated background processing performed by Anthropic systems, acting
        without a user or customer credential.

        - `type: optional "system_actor"`

          default: system_actor

        - `service: optional string or null`

          Name of the automated process that performed the action, when known.

      - `AgentActor object`

        An agent acting under its own identity rather than a user's.

        - `type: optional "agent_actor"`

          default: agent_actor

        - `agent_id: string`

          The agent's ID, such as "cagt_01HX...".

      - `AdminAPIKeyActor object`

        - `type: optional "admin_api_key_actor"`

          default: admin_api_key_actor

        - `admin_api_key_id: string`

        - `ip_address: string`

        - `user_agent: string`

      - `ServiceAccountActor object`

        - `type: optional "service_account_actor"`

          default: service_account_actor

        - `ip_address: string`

        - `service_account_id: string`

        - `user_agent: string`

      - `ScimDirectorySyncActor object`

        - `type: optional "scim_directory_sync_actor"`

          default: scim_directory_sync_actor

        - `directory_id: string`

        - `workos_event_id: string`

        - `idp_connection_type: optional string or null`

      - `FederatedIdentityActor object`

        A federated external workload authenticated via a verified OIDC token.

        Carries the verified issuer, subject, and audience claims from the
        presented JWT.

        - `type: optional "federated_identity_actor"`

          default: federated_identity_actor

        - `issuer: string`

        - `subject: string`

        - `audience: optional array of string`

        - `ip_address: optional string or null`

        - `user_agent: optional string or null`

      - `FederatedActor object`

        An external identity asserted by a trusted provider — a cloud-provider
        gateway or a customer-registered federation issuer — acting without an
        Anthropic-provisioned account or service account.

        - `type: optional "federated_actor"`

          default: federated_actor

        - `provider: Aws or Azure or Gcp or Oidc`

          - `Aws object`

            Asserting party: the AWS account the organization is bound to.

            - `type: optional "aws"`

              default: aws

            - `account_id: string`

            - `signed_principal: string`

              The AWS-signed ARN of the IAM principal that requested the token.

          - `Azure object`

            Asserting party: the Azure subscription the organization is bound to.

            - `type: optional "azure"`

              default: azure

            - `subscription_id: string`

          - `Gcp object`

            Asserting party: the GCP project the organization is bound to.

            - `type: optional "gcp"`

              default: gcp

            - `project_number: string`

          - `Oidc object`

            Asserting party: a customer-registered OIDC federation issuer.

            - `type: optional "oidc"`

              default: oidc

            - `issuer: optional string or null`

              The federation issuer's URL. Null when the presented credential failed verification.

        - `ip_address: optional string or null`

        - `subject: optional string or null`

          The provider's verified identifier for the caller; its form depends on the provider.

        - `user_agent: optional string or null`

      - `AttestedDeviceActor object`

        An attested mobile device authenticated via Apple App Attest.

        - `type: optional "attested_device_actor"`

          default: attested_device_actor

        - `external_client_id: string`

        - `kid_hash: string`

        - `ip_address: optional string or null`

        - `user_agent: optional string or null`

    - `claude_project_id: string`

      Tagged ID of the Claude project the meeting's notes are written to, e.g. "claude_proj_01HX..."; the same project the meeting's other records name.

    - `destination: "email" or "unspecified"`

      Where the notes were sent.

      - `"email"`

      - `"unspecified"`

    - `meeting_assistant_id: string`

      Tagged ID of the run of the meeting assistant whose notes these are, e.g. "mtas_01HX...".

    - `outcome: "failed" or "not_sent" or "sent" or "unspecified"`

      Whether they were sent.

      - `"failed"`

      - `"not_sent"`

      - `"sent"`

      - `"unspecified"`

    - `visibility: "owner_only" or "recipients" or "unspecified"`

      Who the notes were addressed to.

      - `"owner_only"`

      - `"recipients"`

      - `"unspecified"`

    - `id: optional string`

      Unique identifier for the activity e.g. 'activity_abcd1234'

    - `created_at: optional string`

      When this activity occurred.

      format: date-time

    - `organization_id: optional string or null`

      Organization ID this activity is associated with

    - `organization_uuid: optional string or null`

      Organization UUID where the activity occurred. Null when the activity is not tied to an organization (for example, login and logout events or calls to the Compliance API).

    - `recipient_count: optional number or null`

      How many people the notes were sent to.

  - `MeetingTrustedGuestAdded object`

    A member added an external guest to their list of trusted guests for meetings.

    - `type: optional "meeting_trusted_guest_added"`

      default: meeting_trusted_guest_added

    - `actor: APIActor or UserActor or UnauthenticatedUserActor or 9 more`

      - `APIActor object`

        - `type: optional "api_actor"`

          default: api_actor

        - `api_key_id: string`

        - `ip_address: string`

        - `user_agent: string`

      - `UserActor object`

        - `type: optional "user_actor"`

          default: user_actor

        - `email_address: string`

          format: email

        - `ip_address: string`

        - `user_agent: string`

        - `user_id: string`

      - `UnauthenticatedUserActor object`

        - `type: optional "unauthenticated_user_actor"`

          default: unauthenticated_user_actor

        - `ip_address: string`

        - `user_agent: string`

        - `unauthenticated_email_address: optional string or null`

          format: email

      - `AnthropicActor object`

        - `type: optional "anthropic_actor"`

          default: anthropic_actor

        - `email_address: optional string or null`

          format: email

      - `SystemActor object`

        Automated background processing performed by Anthropic systems, acting
        without a user or customer credential.

        - `type: optional "system_actor"`

          default: system_actor

        - `service: optional string or null`

          Name of the automated process that performed the action, when known.

      - `AgentActor object`

        An agent acting under its own identity rather than a user's.

        - `type: optional "agent_actor"`

          default: agent_actor

        - `agent_id: string`

          The agent's ID, such as "cagt_01HX...".

      - `AdminAPIKeyActor object`

        - `type: optional "admin_api_key_actor"`

          default: admin_api_key_actor

        - `admin_api_key_id: string`

        - `ip_address: string`

        - `user_agent: string`

      - `ServiceAccountActor object`

        - `type: optional "service_account_actor"`

          default: service_account_actor

        - `ip_address: string`

        - `service_account_id: string`

        - `user_agent: string`

      - `ScimDirectorySyncActor object`

        - `type: optional "scim_directory_sync_actor"`

          default: scim_directory_sync_actor

        - `directory_id: string`

        - `workos_event_id: string`

        - `idp_connection_type: optional string or null`

      - `FederatedIdentityActor object`

        A federated external workload authenticated via a verified OIDC token.

        Carries the verified issuer, subject, and audience claims from the
        presented JWT.

        - `type: optional "federated_identity_actor"`

          default: federated_identity_actor

        - `issuer: string`

        - `subject: string`

        - `audience: optional array of string`

        - `ip_address: optional string or null`

        - `user_agent: optional string or null`

      - `FederatedActor object`

        An external identity asserted by a trusted provider — a cloud-provider
        gateway or a customer-registered federation issuer — acting without an
        Anthropic-provisioned account or service account.

        - `type: optional "federated_actor"`

          default: federated_actor

        - `provider: Aws or Azure or Gcp or Oidc`

          - `Aws object`

            Asserting party: the AWS account the organization is bound to.

            - `type: optional "aws"`

              default: aws

            - `account_id: string`

            - `signed_principal: string`

              The AWS-signed ARN of the IAM principal that requested the token.

          - `Azure object`

            Asserting party: the Azure subscription the organization is bound to.

            - `type: optional "azure"`

              default: azure

            - `subscription_id: string`

          - `Gcp object`

            Asserting party: the GCP project the organization is bound to.

            - `type: optional "gcp"`

              default: gcp

            - `project_number: string`

          - `Oidc object`

            Asserting party: a customer-registered OIDC federation issuer.

            - `type: optional "oidc"`

              default: oidc

            - `issuer: optional string or null`

              The federation issuer's URL. Null when the presented credential failed verification.

        - `ip_address: optional string or null`

        - `subject: optional string or null`

          The provider's verified identifier for the caller; its form depends on the provider.

        - `user_agent: optional string or null`

      - `AttestedDeviceActor object`

        An attested mobile device authenticated via Apple App Attest.

        - `type: optional "attested_device_actor"`

          default: attested_device_actor

        - `external_client_id: string`

        - `kid_hash: string`

        - `ip_address: optional string or null`

        - `user_agent: optional string or null`

    - `trusted_guest_id: string`

      Tagged ID of the guest, e.g. "mttg_01HX...": the same for every record of the same guest in this organization.

    - `id: optional string`

      Unique identifier for the activity e.g. 'activity_abcd1234'

    - `created_at: optional string`

      When this activity occurred.

      format: date-time

    - `organization_id: optional string or null`

      Organization ID this activity is associated with

    - `organization_uuid: optional string or null`

      Organization UUID where the activity occurred. Null when the activity is not tied to an organization (for example, login and logout events or calls to the Compliance API).

  - `MeetingTrustedGuestRemoved object`

    A member removed an external guest from their list of trusted guests for meetings.

    - `type: optional "meeting_trusted_guest_removed"`

      default: meeting_trusted_guest_removed

    - `actor: APIActor or UserActor or UnauthenticatedUserActor or 9 more`

      - `APIActor object`

        - `type: optional "api_actor"`

          default: api_actor

        - `api_key_id: string`

        - `ip_address: string`

        - `user_agent: string`

      - `UserActor object`

        - `type: optional "user_actor"`

          default: user_actor

        - `email_address: string`

          format: email

        - `ip_address: string`

        - `user_agent: string`

        - `user_id: string`

      - `UnauthenticatedUserActor object`

        - `type: optional "unauthenticated_user_actor"`

          default: unauthenticated_user_actor

        - `ip_address: string`

        - `user_agent: string`

        - `unauthenticated_email_address: optional string or null`

          format: email

      - `AnthropicActor object`

        - `type: optional "anthropic_actor"`

          default: anthropic_actor

        - `email_address: optional string or null`

          format: email

      - `SystemActor object`

        Automated background processing performed by Anthropic systems, acting
        without a user or customer credential.

        - `type: optional "system_actor"`

          default: system_actor

        - `service: optional string or null`

          Name of the automated process that performed the action, when known.

      - `AgentActor object`

        An agent acting under its own identity rather than a user's.

        - `type: optional "agent_actor"`

          default: agent_actor

        - `agent_id: string`

          The agent's ID, such as "cagt_01HX...".

      - `AdminAPIKeyActor object`

        - `type: optional "admin_api_key_actor"`

          default: admin_api_key_actor

        - `admin_api_key_id: string`

        - `ip_address: string`

        - `user_agent: string`

      - `ServiceAccountActor object`

        - `type: optional "service_account_actor"`

          default: service_account_actor

        - `ip_address: string`

        - `service_account_id: string`

        - `user_agent: string`

      - `ScimDirectorySyncActor object`

        - `type: optional "scim_directory_sync_actor"`

          default: scim_directory_sync_actor

        - `directory_id: string`

        - `workos_event_id: string`

        - `idp_connection_type: optional string or null`

      - `FederatedIdentityActor object`

        A federated external workload authenticated via a verified OIDC token.

        Carries the verified issuer, subject, and audience claims from the
        presented JWT.

        - `type: optional "federated_identity_actor"`

          default: federated_identity_actor

        - `issuer: string`

        - `subject: string`

        - `audience: optional array of string`

        - `ip_address: optional string or null`

        - `user_agent: optional string or null`

      - `FederatedActor object`

        An external identity asserted by a trusted provider — a cloud-provider
        gateway or a customer-registered federation issuer — acting without an
        Anthropic-provisioned account or service account.

        - `type: optional "federated_actor"`

          default: federated_actor

        - `provider: Aws or Azure or Gcp or Oidc`

          - `Aws object`

            Asserting party: the AWS account the organization is bound to.

            - `type: optional "aws"`

              default: aws

            - `account_id: string`

            - `signed_principal: string`

              The AWS-signed ARN of the IAM principal that requested the token.

          - `Azure object`

            Asserting party: the Azure subscription the organization is bound to.

            - `type: optional "azure"`

              default: azure

            - `subscription_id: string`

          - `Gcp object`

            Asserting party: the GCP project the organization is bound to.

            - `type: optional "gcp"`

              default: gcp

            - `project_number: string`

          - `Oidc object`

            Asserting party: a customer-registered OIDC federation issuer.

            - `type: optional "oidc"`

              default: oidc

            - `issuer: optional string or null`

              The federation issuer's URL. Null when the presented credential failed verification.

        - `ip_address: optional string or null`

        - `subject: optional string or null`

          The provider's verified identifier for the caller; its form depends on the provider.

        - `user_agent: optional string or null`

      - `AttestedDeviceActor object`

        An attested mobile device authenticated via Apple App Attest.

        - `type: optional "attested_device_actor"`

          default: attested_device_actor

        - `external_client_id: string`

        - `kid_hash: string`

        - `ip_address: optional string or null`

        - `user_agent: optional string or null`

    - `trusted_guest_id: string`

      Tagged ID of the guest, as on meeting_trusted_guest_added.

    - `id: optional string`

      Unique identifier for the activity e.g. 'activity_abcd1234'

    - `created_at: optional string`

      When this activity occurred.

      format: date-time

    - `organization_id: optional string or null`

      Organization ID this activity is associated with

    - `organization_uuid: optional string or null`

      Organization UUID where the activity occurred. Null when the activity is not tied to an organization (for example, login and logout events or calls to the Compliance API).

  - `OrgAnalyticsAPICapabilityUpdated object`

    Organization analytics_api capability was enabled or disabled.

    - `type: optional "org_analytics_api_capability_updated"`

      default: org_analytics_api_capability_updated

    - `actor: APIActor or UserActor or UnauthenticatedUserActor or 9 more`

      - `APIActor object`

        - `type: optional "api_actor"`

          default: api_actor

        - `api_key_id: string`

        - `ip_address: string`

        - `user_agent: string`

      - `UserActor object`

        - `type: optional "user_actor"`

          default: user_actor

        - `email_address: string`

          format: email

        - `ip_address: string`

        - `user_agent: string`

        - `user_id: string`

      - `UnauthenticatedUserActor object`

        - `type: optional "unauthenticated_user_actor"`

          default: unauthenticated_user_actor

        - `ip_address: string`

        - `user_agent: string`

        - `unauthenticated_email_address: optional string or null`

          format: email

      - `AnthropicActor object`

        - `type: optional "anthropic_actor"`

          default: anthropic_actor

        - `email_address: optional string or null`

          format: email

      - `SystemActor object`

        Automated background processing performed by Anthropic systems, acting
        without a user or customer credential.

        - `type: optional "system_actor"`

          default: system_actor

        - `service: optional string or null`

          Name of the automated process that performed the action, when known.

      - `AgentActor object`

        An agent acting under its own identity rather than a user's.

        - `type: optional "agent_actor"`

          default: agent_actor

        - `agent_id: string`

          The agent's ID, such as "cagt_01HX...".

      - `AdminAPIKeyActor object`

        - `type: optional "admin_api_key_actor"`

          default: admin_api_key_actor

        - `admin_api_key_id: string`

        - `ip_address: string`

        - `user_agent: string`

      - `ServiceAccountActor object`

        - `type: optional "service_account_actor"`

          default: service_account_actor

        - `ip_address: string`

        - `service_account_id: string`

        - `user_agent: string`

      - `ScimDirectorySyncActor object`

        - `type: optional "scim_directory_sync_actor"`

          default: scim_directory_sync_actor

        - `directory_id: string`

        - `workos_event_id: string`

        - `idp_connection_type: optional string or null`

      - `FederatedIdentityActor object`

        A federated external workload authenticated via a verified OIDC token.

        Carries the verified issuer, subject, and audience claims from the
        presented JWT.

        - `type: optional "federated_identity_actor"`

          default: federated_identity_actor

        - `issuer: string`

        - `subject: string`

        - `audience: optional array of string`

        - `ip_address: optional string or null`

        - `user_agent: optional string or null`

      - `FederatedActor object`

        An external identity asserted by a trusted provider — a cloud-provider
        gateway or a customer-registered federation issuer — acting without an
        Anthropic-provisioned account or service account.

        - `type: optional "federated_actor"`

          default: federated_actor

        - `provider: Aws or Azure or Gcp or Oidc`

          - `Aws object`

            Asserting party: the AWS account the organization is bound to.

            - `type: optional "aws"`

              default: aws

            - `account_id: string`

            - `signed_principal: string`

              The AWS-signed ARN of the IAM principal that requested the token.

          - `Azure object`

            Asserting party: the Azure subscription the organization is bound to.

            - `type: optional "azure"`

              default: azure

            - `subscription_id: string`

          - `Gcp object`

            Asserting party: the GCP project the organization is bound to.

            - `type: optional "gcp"`

              default: gcp

            - `project_number: string`

          - `Oidc object`

            Asserting party: a customer-registered OIDC federation issuer.

            - `type: optional "oidc"`

              default: oidc

            - `issuer: optional string or null`

              The federation issuer's URL. Null when the presented credential failed verification.

        - `ip_address: optional string or null`

        - `subject: optional string or null`

          The provider's verified identifier for the caller; its form depends on the provider.

        - `user_agent: optional string or null`

      - `AttestedDeviceActor object`

        An attested mobile device authenticated via Apple App Attest.

        - `type: optional "attested_device_actor"`

          default: attested_device_actor

        - `external_client_id: string`

        - `kid_hash: string`

        - `ip_address: optional string or null`

        - `user_agent: optional string or null`

    - `id: optional string`

      Unique identifier for the activity e.g. 'activity_abcd1234'

    - `created_at: optional string`

      When this activity occurred.

      format: date-time

    - `current_value: optional boolean or null`

      Whether the analytics API capability is enabled immediately after this change

    - `organization_id: optional string or null`

      Organization ID this activity is associated with

    - `organization_uuid: optional string or null`

      Organization UUID where the activity occurred. Null when the activity is not tied to an organization (for example, login and logout events or calls to the Compliance API).

    - `previous_value: optional boolean or null`

      Whether the analytics API capability was enabled immediately before this change

  - `OrgBanAppealSubmitted object`

    A member asked Anthropic to review a ban on the organization.

    - `type: optional "org_ban_appeal_submitted"`

      default: org_ban_appeal_submitted

    - `actor: APIActor or UserActor or UnauthenticatedUserActor or 9 more`

      - `APIActor object`

        - `type: optional "api_actor"`

          default: api_actor

        - `api_key_id: string`

        - `ip_address: string`

        - `user_agent: string`

      - `UserActor object`

        - `type: optional "user_actor"`

          default: user_actor

        - `email_address: string`

          format: email

        - `ip_address: string`

        - `user_agent: string`

        - `user_id: string`

      - `UnauthenticatedUserActor object`

        - `type: optional "unauthenticated_user_actor"`

          default: unauthenticated_user_actor

        - `ip_address: string`

        - `user_agent: string`

        - `unauthenticated_email_address: optional string or null`

          format: email

      - `AnthropicActor object`

        - `type: optional "anthropic_actor"`

          default: anthropic_actor

        - `email_address: optional string or null`

          format: email

      - `SystemActor object`

        Automated background processing performed by Anthropic systems, acting
        without a user or customer credential.

        - `type: optional "system_actor"`

          default: system_actor

        - `service: optional string or null`

          Name of the automated process that performed the action, when known.

      - `AgentActor object`

        An agent acting under its own identity rather than a user's.

        - `type: optional "agent_actor"`

          default: agent_actor

        - `agent_id: string`

          The agent's ID, such as "cagt_01HX...".

      - `AdminAPIKeyActor object`

        - `type: optional "admin_api_key_actor"`

          default: admin_api_key_actor

        - `admin_api_key_id: string`

        - `ip_address: string`

        - `user_agent: string`

      - `ServiceAccountActor object`

        - `type: optional "service_account_actor"`

          default: service_account_actor

        - `ip_address: string`

        - `service_account_id: string`

        - `user_agent: string`

      - `ScimDirectorySyncActor object`

        - `type: optional "scim_directory_sync_actor"`

          default: scim_directory_sync_actor

        - `directory_id: string`

        - `workos_event_id: string`

        - `idp_connection_type: optional string or null`

      - `FederatedIdentityActor object`

        A federated external workload authenticated via a verified OIDC token.

        Carries the verified issuer, subject, and audience claims from the
        presented JWT.

        - `type: optional "federated_identity_actor"`

          default: federated_identity_actor

        - `issuer: string`

        - `subject: string`

        - `audience: optional array of string`

        - `ip_address: optional string or null`

        - `user_agent: optional string or null`

      - `FederatedActor object`

        An external identity asserted by a trusted provider — a cloud-provider
        gateway or a customer-registered federation issuer — acting without an
        Anthropic-provisioned account or service account.

        - `type: optional "federated_actor"`

          default: federated_actor

        - `provider: Aws or Azure or Gcp or Oidc`

          - `Aws object`

            Asserting party: the AWS account the organization is bound to.

            - `type: optional "aws"`

              default: aws

            - `account_id: string`

            - `signed_principal: string`

              The AWS-signed ARN of the IAM principal that requested the token.

          - `Azure object`

            Asserting party: the Azure subscription the organization is bound to.

            - `type: optional "azure"`

              default: azure

            - `subscription_id: string`

          - `Gcp object`

            Asserting party: the GCP project the organization is bound to.

            - `type: optional "gcp"`

              default: gcp

            - `project_number: string`

          - `Oidc object`

            Asserting party: a customer-registered OIDC federation issuer.

            - `type: optional "oidc"`

              default: oidc

            - `issuer: optional string or null`

              The federation issuer's URL. Null when the presented credential failed verification.

        - `ip_address: optional string or null`

        - `subject: optional string or null`

          The provider's verified identifier for the caller; its form depends on the provider.

        - `user_agent: optional string or null`

      - `AttestedDeviceActor object`

        An attested mobile device authenticated via Apple App Attest.

        - `type: optional "attested_device_actor"`

          default: attested_device_actor

        - `external_client_id: string`

        - `kid_hash: string`

        - `ip_address: optional string or null`

        - `user_agent: optional string or null`

    - `id: optional string`

      Unique identifier for the activity e.g. 'activity_abcd1234'

    - `created_at: optional string`

      When this activity occurred.

      format: date-time

    - `organization_id: optional string or null`

      Organization ID this activity is associated with

    - `organization_uuid: optional string or null`

      Organization UUID where the activity occurred. Null when the activity is not tied to an organization (for example, login and logout events or calls to the Compliance API).

  - `OrgBulkDeleteInitiated object`

    Organization bulk deletion was initiated.

    - `type: optional "org_bulk_delete_initiated"`

      default: org_bulk_delete_initiated

    - `actor: APIActor or UserActor or UnauthenticatedUserActor or 9 more`

      - `APIActor object`

        - `type: optional "api_actor"`

          default: api_actor

        - `api_key_id: string`

        - `ip_address: string`

        - `user_agent: string`

      - `UserActor object`

        - `type: optional "user_actor"`

          default: user_actor

        - `email_address: string`

          format: email

        - `ip_address: string`

        - `user_agent: string`

        - `user_id: string`

      - `UnauthenticatedUserActor object`

        - `type: optional "unauthenticated_user_actor"`

          default: unauthenticated_user_actor

        - `ip_address: string`

        - `user_agent: string`

        - `unauthenticated_email_address: optional string or null`

          format: email

      - `AnthropicActor object`

        - `type: optional "anthropic_actor"`

          default: anthropic_actor

        - `email_address: optional string or null`

          format: email

      - `SystemActor object`

        Automated background processing performed by Anthropic systems, acting
        without a user or customer credential.

        - `type: optional "system_actor"`

          default: system_actor

        - `service: optional string or null`

          Name of the automated process that performed the action, when known.

      - `AgentActor object`

        An agent acting under its own identity rather than a user's.

        - `type: optional "agent_actor"`

          default: agent_actor

        - `agent_id: string`

          The agent's ID, such as "cagt_01HX...".

      - `AdminAPIKeyActor object`

        - `type: optional "admin_api_key_actor"`

          default: admin_api_key_actor

        - `admin_api_key_id: string`

        - `ip_address: string`

        - `user_agent: string`

      - `ServiceAccountActor object`

        - `type: optional "service_account_actor"`

          default: service_account_actor

        - `ip_address: string`

        - `service_account_id: string`

        - `user_agent: string`

      - `ScimDirectorySyncActor object`

        - `type: optional "scim_directory_sync_actor"`

          default: scim_directory_sync_actor

        - `directory_id: string`

        - `workos_event_id: string`

        - `idp_connection_type: optional string or null`

      - `FederatedIdentityActor object`

        A federated external workload authenticated via a verified OIDC token.

        Carries the verified issuer, subject, and audience claims from the
        presented JWT.

        - `type: optional "federated_identity_actor"`

          default: federated_identity_actor

        - `issuer: string`

        - `subject: string`

        - `audience: optional array of string`

        - `ip_address: optional string or null`

        - `user_agent: optional string or null`

      - `FederatedActor object`

        An external identity asserted by a trusted provider — a cloud-provider
        gateway or a customer-registered federation issuer — acting without an
        Anthropic-provisioned account or service account.

        - `type: optional "federated_actor"`

          default: federated_actor

        - `provider: Aws or Azure or Gcp or Oidc`

          - `Aws object`

            Asserting party: the AWS account the organization is bound to.

            - `type: optional "aws"`

              default: aws

            - `account_id: string`

            - `signed_principal: string`

              The AWS-signed ARN of the IAM principal that requested the token.

          - `Azure object`

            Asserting party: the Azure subscription the organization is bound to.

            - `type: optional "azure"`

              default: azure

            - `subscription_id: string`

          - `Gcp object`

            Asserting party: the GCP project the organization is bound to.

            - `type: optional "gcp"`

              default: gcp

            - `project_number: string`

          - `Oidc object`

            Asserting party: a customer-registered OIDC federation issuer.

            - `type: optional "oidc"`

              default: oidc

            - `issuer: optional string or null`

              The federation issuer's URL. Null when the presented credential failed verification.

        - `ip_address: optional string or null`

        - `subject: optional string or null`

          The provider's verified identifier for the caller; its form depends on the provider.

        - `user_agent: optional string or null`

      - `AttestedDeviceActor object`

        An attested mobile device authenticated via Apple App Attest.

        - `type: optional "attested_device_actor"`

          default: attested_device_actor

        - `external_client_id: string`

        - `kid_hash: string`

        - `ip_address: optional string or null`

        - `user_agent: optional string or null`

    - `id: optional string`

      Unique identifier for the activity e.g. 'activity_abcd1234'

    - `created_at: optional string`

      When this activity occurred.

      format: date-time

    - `organization_id: optional string or null`

      Organization ID this activity is associated with

    - `organization_uuid: optional string or null`

      Organization UUID where the activity occurred. Null when the activity is not tied to an organization (for example, login and logout events or calls to the Compliance API).

  - `OrgCapabilityGrantAdded object`

    A capability grant was added to a workspace, a role, or a cloud account linked in the Verification Portal.

    - `type: optional "org_capability_grant_added"`

      default: org_capability_grant_added

    - `actor: APIActor or UserActor or UnauthenticatedUserActor or 9 more`

      - `APIActor object`

        - `type: optional "api_actor"`

          default: api_actor

        - `api_key_id: string`

        - `ip_address: string`

        - `user_agent: string`

      - `UserActor object`

        - `type: optional "user_actor"`

          default: user_actor

        - `email_address: string`

          format: email

        - `ip_address: string`

        - `user_agent: string`

        - `user_id: string`

      - `UnauthenticatedUserActor object`

        - `type: optional "unauthenticated_user_actor"`

          default: unauthenticated_user_actor

        - `ip_address: string`

        - `user_agent: string`

        - `unauthenticated_email_address: optional string or null`

          format: email

      - `AnthropicActor object`

        - `type: optional "anthropic_actor"`

          default: anthropic_actor

        - `email_address: optional string or null`

          format: email

      - `SystemActor object`

        Automated background processing performed by Anthropic systems, acting
        without a user or customer credential.

        - `type: optional "system_actor"`

          default: system_actor

        - `service: optional string or null`

          Name of the automated process that performed the action, when known.

      - `AgentActor object`

        An agent acting under its own identity rather than a user's.

        - `type: optional "agent_actor"`

          default: agent_actor

        - `agent_id: string`

          The agent's ID, such as "cagt_01HX...".

      - `AdminAPIKeyActor object`

        - `type: optional "admin_api_key_actor"`

          default: admin_api_key_actor

        - `admin_api_key_id: string`

        - `ip_address: string`

        - `user_agent: string`

      - `ServiceAccountActor object`

        - `type: optional "service_account_actor"`

          default: service_account_actor

        - `ip_address: string`

        - `service_account_id: string`

        - `user_agent: string`

      - `ScimDirectorySyncActor object`

        - `type: optional "scim_directory_sync_actor"`

          default: scim_directory_sync_actor

        - `directory_id: string`

        - `workos_event_id: string`

        - `idp_connection_type: optional string or null`

      - `FederatedIdentityActor object`

        A federated external workload authenticated via a verified OIDC token.

        Carries the verified issuer, subject, and audience claims from the
        presented JWT.

        - `type: optional "federated_identity_actor"`

          default: federated_identity_actor

        - `issuer: string`

        - `subject: string`

        - `audience: optional array of string`

        - `ip_address: optional string or null`

        - `user_agent: optional string or null`

      - `FederatedActor object`

        An external identity asserted by a trusted provider — a cloud-provider
        gateway or a customer-registered federation issuer — acting without an
        Anthropic-provisioned account or service account.

        - `type: optional "federated_actor"`

          default: federated_actor

        - `provider: Aws or Azure or Gcp or Oidc`

          - `Aws object`

            Asserting party: the AWS account the organization is bound to.

            - `type: optional "aws"`

              default: aws

            - `account_id: string`

            - `signed_principal: string`

              The AWS-signed ARN of the IAM principal that requested the token.

          - `Azure object`

            Asserting party: the Azure subscription the organization is bound to.

            - `type: optional "azure"`

              default: azure

            - `subscription_id: string`

          - `Gcp object`

            Asserting party: the GCP project the organization is bound to.

            - `type: optional "gcp"`

              default: gcp

            - `project_number: string`

          - `Oidc object`

            Asserting party: a customer-registered OIDC federation issuer.

            - `type: optional "oidc"`

              default: oidc

            - `issuer: optional string or null`

              The federation issuer's URL. Null when the presented credential failed verification.

        - `ip_address: optional string or null`

        - `subject: optional string or null`

          The provider's verified identifier for the caller; its form depends on the provider.

        - `user_agent: optional string or null`

      - `AttestedDeviceActor object`

        An attested mobile device authenticated via Apple App Attest.

        - `type: optional "attested_device_actor"`

          default: attested_device_actor

        - `external_client_id: string`

        - `kid_hash: string`

        - `ip_address: optional string or null`

        - `user_agent: optional string or null`

    - `grant_type: string`

      The type of capability grant that was added.

    - `principal_id: string`

      The principal the grant was added to: the tagged ID of a workspace or role, an AWS account ID, or a Google Cloud project number.

    - `principal_type: "aws_account" or "google_cloud_project" or "rbac_role" or 2 more`

      The kind of principal the grant was added to (values may be added over time).

      - `"aws_account"`

      - `"google_cloud_project"`

      - `"rbac_role"`

      - `"unspecified"`

      - `"workspace"`

    - `id: optional string`

      Unique identifier for the activity e.g. 'activity_abcd1234'

    - `created_at: optional string`

      When this activity occurred.

      format: date-time

    - `organization_id: optional string or null`

      Organization ID this activity is associated with

    - `organization_uuid: optional string or null`

      Organization UUID where the activity occurred. Null when the activity is not tied to an organization (for example, login and logout events or calls to the Compliance API).

  - `OrgCapabilityGrantRemoved object`

    A capability grant was removed from a workspace, a role, or a cloud account linked in the Verification Portal.

    - `type: optional "org_capability_grant_removed"`

      default: org_capability_grant_removed

    - `actor: APIActor or UserActor or UnauthenticatedUserActor or 9 more`

      - `APIActor object`

        - `type: optional "api_actor"`

          default: api_actor

        - `api_key_id: string`

        - `ip_address: string`

        - `user_agent: string`

      - `UserActor object`

        - `type: optional "user_actor"`

          default: user_actor

        - `email_address: string`

          format: email

        - `ip_address: string`

        - `user_agent: string`

        - `user_id: string`

      - `UnauthenticatedUserActor object`

        - `type: optional "unauthenticated_user_actor"`

          default: unauthenticated_user_actor

        - `ip_address: string`

        - `user_agent: string`

        - `unauthenticated_email_address: optional string or null`

          format: email

      - `AnthropicActor object`

        - `type: optional "anthropic_actor"`

          default: anthropic_actor

        - `email_address: optional string or null`

          format: email

      - `SystemActor object`

        Automated background processing performed by Anthropic systems, acting
        without a user or customer credential.

        - `type: optional "system_actor"`

          default: system_actor

        - `service: optional string or null`

          Name of the automated process that performed the action, when known.

      - `AgentActor object`

        An agent acting under its own identity rather than a user's.

        - `type: optional "agent_actor"`

          default: agent_actor

        - `agent_id: string`

          The agent's ID, such as "cagt_01HX...".

      - `AdminAPIKeyActor object`

        - `type: optional "admin_api_key_actor"`

          default: admin_api_key_actor

        - `admin_api_key_id: string`

        - `ip_address: string`

        - `user_agent: string`

      - `ServiceAccountActor object`

        - `type: optional "service_account_actor"`

          default: service_account_actor

        - `ip_address: string`

        - `service_account_id: string`

        - `user_agent: string`

      - `ScimDirectorySyncActor object`

        - `type: optional "scim_directory_sync_actor"`

          default: scim_directory_sync_actor

        - `directory_id: string`

        - `workos_event_id: string`

        - `idp_connection_type: optional string or null`

      - `FederatedIdentityActor object`

        A federated external workload authenticated via a verified OIDC token.

        Carries the verified issuer, subject, and audience claims from the
        presented JWT.

        - `type: optional "federated_identity_actor"`

          default: federated_identity_actor

        - `issuer: string`

        - `subject: string`

        - `audience: optional array of string`

        - `ip_address: optional string or null`

        - `user_agent: optional string or null`

      - `FederatedActor object`

        An external identity asserted by a trusted provider — a cloud-provider
        gateway or a customer-registered federation issuer — acting without an
        Anthropic-provisioned account or service account.

        - `type: optional "federated_actor"`

          default: federated_actor

        - `provider: Aws or Azure or Gcp or Oidc`

          - `Aws object`

            Asserting party: the AWS account the organization is bound to.

            - `type: optional "aws"`

              default: aws

            - `account_id: string`

            - `signed_principal: string`

              The AWS-signed ARN of the IAM principal that requested the token.

          - `Azure object`

            Asserting party: the Azure subscription the organization is bound to.

            - `type: optional "azure"`

              default: azure

            - `subscription_id: string`

          - `Gcp object`

            Asserting party: the GCP project the organization is bound to.

            - `type: optional "gcp"`

              default: gcp

            - `project_number: string`

          - `Oidc object`

            Asserting party: a customer-registered OIDC federation issuer.

            - `type: optional "oidc"`

              default: oidc

            - `issuer: optional string or null`

              The federation issuer's URL. Null when the presented credential failed verification.

        - `ip_address: optional string or null`

        - `subject: optional string or null`

          The provider's verified identifier for the caller; its form depends on the provider.

        - `user_agent: optional string or null`

      - `AttestedDeviceActor object`

        An attested mobile device authenticated via Apple App Attest.

        - `type: optional "attested_device_actor"`

          default: attested_device_actor

        - `external_client_id: string`

        - `kid_hash: string`

        - `ip_address: optional string or null`

        - `user_agent: optional string or null`

    - `grant_type: string`

      The type of capability grant that was removed.

    - `principal_id: string`

      The principal the grant was removed from: the tagged ID of a workspace or role, an AWS account ID, or a Google Cloud project number.

    - `principal_type: "aws_account" or "google_cloud_project" or "rbac_role" or 2 more`

      The kind of principal the grant was removed from (values may be added over time).

      - `"aws_account"`

      - `"google_cloud_project"`

      - `"rbac_role"`

      - `"unspecified"`

      - `"workspace"`

    - `id: optional string`

      Unique identifier for the activity e.g. 'activity_abcd1234'

    - `created_at: optional string`

      When this activity occurred.

      format: date-time

    - `organization_id: optional string or null`

      Organization ID this activity is associated with

    - `organization_uuid: optional string or null`

      Organization UUID where the activity occurred. Null when the activity is not tied to an organization (for example, login and logout events or calls to the Compliance API).

  - `OrgChatCoworkUnifiedDisabled object`

    The organization's setting for the unified Chat and Cowork experience was turned off.

    - `type: optional "org_chat_cowork_unified_disabled"`

      default: org_chat_cowork_unified_disabled

    - `actor: APIActor or UserActor or UnauthenticatedUserActor or 9 more`

      - `APIActor object`

        - `type: optional "api_actor"`

          default: api_actor

        - `api_key_id: string`

        - `ip_address: string`

        - `user_agent: string`

      - `UserActor object`

        - `type: optional "user_actor"`

          default: user_actor

        - `email_address: string`

          format: email

        - `ip_address: string`

        - `user_agent: string`

        - `user_id: string`

      - `UnauthenticatedUserActor object`

        - `type: optional "unauthenticated_user_actor"`

          default: unauthenticated_user_actor

        - `ip_address: string`

        - `user_agent: string`

        - `unauthenticated_email_address: optional string or null`

          format: email

      - `AnthropicActor object`

        - `type: optional "anthropic_actor"`

          default: anthropic_actor

        - `email_address: optional string or null`

          format: email

      - `SystemActor object`

        Automated background processing performed by Anthropic systems, acting
        without a user or customer credential.

        - `type: optional "system_actor"`

          default: system_actor

        - `service: optional string or null`

          Name of the automated process that performed the action, when known.

      - `AgentActor object`

        An agent acting under its own identity rather than a user's.

        - `type: optional "agent_actor"`

          default: agent_actor

        - `agent_id: string`

          The agent's ID, such as "cagt_01HX...".

      - `AdminAPIKeyActor object`

        - `type: optional "admin_api_key_actor"`

          default: admin_api_key_actor

        - `admin_api_key_id: string`

        - `ip_address: string`

        - `user_agent: string`

      - `ServiceAccountActor object`

        - `type: optional "service_account_actor"`

          default: service_account_actor

        - `ip_address: string`

        - `service_account_id: string`

        - `user_agent: string`

      - `ScimDirectorySyncActor object`

        - `type: optional "scim_directory_sync_actor"`

          default: scim_directory_sync_actor

        - `directory_id: string`

        - `workos_event_id: string`

        - `idp_connection_type: optional string or null`

      - `FederatedIdentityActor object`

        A federated external workload authenticated via a verified OIDC token.

        Carries the verified issuer, subject, and audience claims from the
        presented JWT.

        - `type: optional "federated_identity_actor"`

          default: federated_identity_actor

        - `issuer: string`

        - `subject: string`

        - `audience: optional array of string`

        - `ip_address: optional string or null`

        - `user_agent: optional string or null`

      - `FederatedActor object`

        An external identity asserted by a trusted provider — a cloud-provider
        gateway or a customer-registered federation issuer — acting without an
        Anthropic-provisioned account or service account.

        - `type: optional "federated_actor"`

          default: federated_actor

        - `provider: Aws or Azure or Gcp or Oidc`

          - `Aws object`

            Asserting party: the AWS account the organization is bound to.

            - `type: optional "aws"`

              default: aws

            - `account_id: string`

            - `signed_principal: string`

              The AWS-signed ARN of the IAM principal that requested the token.

          - `Azure object`

            Asserting party: the Azure subscription the organization is bound to.

            - `type: optional "azure"`

              default: azure

            - `subscription_id: string`

          - `Gcp object`

            Asserting party: the GCP project the organization is bound to.

            - `type: optional "gcp"`

              default: gcp

            - `project_number: string`

          - `Oidc object`

            Asserting party: a customer-registered OIDC federation issuer.

            - `type: optional "oidc"`

              default: oidc

            - `issuer: optional string or null`

              The federation issuer's URL. Null when the presented credential failed verification.

        - `ip_address: optional string or null`

        - `subject: optional string or null`

          The provider's verified identifier for the caller; its form depends on the provider.

        - `user_agent: optional string or null`

      - `AttestedDeviceActor object`

        An attested mobile device authenticated via Apple App Attest.

        - `type: optional "attested_device_actor"`

          default: attested_device_actor

        - `external_client_id: string`

        - `kid_hash: string`

        - `ip_address: optional string or null`

        - `user_agent: optional string or null`

    - `id: optional string`

      Unique identifier for the activity e.g. 'activity_abcd1234'

    - `created_at: optional string`

      When this activity occurred.

      format: date-time

    - `current_value: optional boolean or null`

      Setting value immediately after this change

    - `organization_id: optional string or null`

      Organization ID this activity is associated with

    - `organization_uuid: optional string or null`

      Organization UUID where the activity occurred. Null when the activity is not tied to an organization (for example, login and logout events or calls to the Compliance API).

    - `previous_value: optional boolean or null`

      Setting value immediately before this change

  - `OrgChatCoworkUnifiedEnabled object`

    The organization's setting for the unified Chat and Cowork experience was turned on.

    - `type: optional "org_chat_cowork_unified_enabled"`

      default: org_chat_cowork_unified_enabled

    - `actor: APIActor or UserActor or UnauthenticatedUserActor or 9 more`

      - `APIActor object`

        - `type: optional "api_actor"`

          default: api_actor

        - `api_key_id: string`

        - `ip_address: string`

        - `user_agent: string`

      - `UserActor object`

        - `type: optional "user_actor"`

          default: user_actor

        - `email_address: string`

          format: email

        - `ip_address: string`

        - `user_agent: string`

        - `user_id: string`

      - `UnauthenticatedUserActor object`

        - `type: optional "unauthenticated_user_actor"`

          default: unauthenticated_user_actor

        - `ip_address: string`

        - `user_agent: string`

        - `unauthenticated_email_address: optional string or null`

          format: email

      - `AnthropicActor object`

        - `type: optional "anthropic_actor"`

          default: anthropic_actor

        - `email_address: optional string or null`

          format: email

      - `SystemActor object`

        Automated background processing performed by Anthropic systems, acting
        without a user or customer credential.

        - `type: optional "system_actor"`

          default: system_actor

        - `service: optional string or null`

          Name of the automated process that performed the action, when known.

      - `AgentActor object`

        An agent acting under its own identity rather than a user's.

        - `type: optional "agent_actor"`

          default: agent_actor

        - `agent_id: string`

          The agent's ID, such as "cagt_01HX...".

      - `AdminAPIKeyActor object`

        - `type: optional "admin_api_key_actor"`

          default: admin_api_key_actor

        - `admin_api_key_id: string`

        - `ip_address: string`

        - `user_agent: string`

      - `ServiceAccountActor object`

        - `type: optional "service_account_actor"`

          default: service_account_actor

        - `ip_address: string`

        - `service_account_id: string`

        - `user_agent: string`

      - `ScimDirectorySyncActor object`

        - `type: optional "scim_directory_sync_actor"`

          default: scim_directory_sync_actor

        - `directory_id: string`

        - `workos_event_id: string`

        - `idp_connection_type: optional string or null`

      - `FederatedIdentityActor object`

        A federated external workload authenticated via a verified OIDC token.

        Carries the verified issuer, subject, and audience claims from the
        presented JWT.

        - `type: optional "federated_identity_actor"`

          default: federated_identity_actor

        - `issuer: string`

        - `subject: string`

        - `audience: optional array of string`

        - `ip_address: optional string or null`

        - `user_agent: optional string or null`

      - `FederatedActor object`

        An external identity asserted by a trusted provider — a cloud-provider
        gateway or a customer-registered federation issuer — acting without an
        Anthropic-provisioned account or service account.

        - `type: optional "federated_actor"`

          default: federated_actor

        - `provider: Aws or Azure or Gcp or Oidc`

          - `Aws object`

            Asserting party: the AWS account the organization is bound to.

            - `type: optional "aws"`

              default: aws

            - `account_id: string`

            - `signed_principal: string`

              The AWS-signed ARN of the IAM principal that requested the token.

          - `Azure object`

            Asserting party: the Azure subscription the organization is bound to.

            - `type: optional "azure"`

              default: azure

            - `subscription_id: string`

          - `Gcp object`

            Asserting party: the GCP project the organization is bound to.

            - `type: optional "gcp"`

              default: gcp

            - `project_number: string`

          - `Oidc object`

            Asserting party: a customer-registered OIDC federation issuer.

            - `type: optional "oidc"`

              default: oidc

            - `issuer: optional string or null`

              The federation issuer's URL. Null when the presented credential failed verification.

        - `ip_address: optional string or null`

        - `subject: optional string or null`

          The provider's verified identifier for the caller; its form depends on the provider.

        - `user_agent: optional string or null`

      - `AttestedDeviceActor object`

        An attested mobile device authenticated via Apple App Attest.

        - `type: optional "attested_device_actor"`

          default: attested_device_actor

        - `external_client_id: string`

        - `kid_hash: string`

        - `ip_address: optional string or null`

        - `user_agent: optional string or null`

    - `id: optional string`

      Unique identifier for the activity e.g. 'activity_abcd1234'

    - `created_at: optional string`

      When this activity occurred.

      format: date-time

    - `current_value: optional boolean or null`

      Setting value immediately after this change

    - `organization_id: optional string or null`

      Organization ID this activity is associated with

    - `organization_uuid: optional string or null`

      Organization UUID where the activity occurred. Null when the activity is not tied to an organization (for example, login and logout events or calls to the Compliance API).

    - `previous_value: optional boolean or null`

      Setting value immediately before this change

  - `OrgClaudeCodeDataSharingDisabled object`

    Organization Claude Code data sharing was disabled.

    - `type: optional "org_claude_code_data_sharing_disabled"`

      default: org_claude_code_data_sharing_disabled

    - `actor: APIActor or UserActor or UnauthenticatedUserActor or 9 more`

      - `APIActor object`

        - `type: optional "api_actor"`

          default: api_actor

        - `api_key_id: string`

        - `ip_address: string`

        - `user_agent: string`

      - `UserActor object`

        - `type: optional "user_actor"`

          default: user_actor

        - `email_address: string`

          format: email

        - `ip_address: string`

        - `user_agent: string`

        - `user_id: string`

      - `UnauthenticatedUserActor object`

        - `type: optional "unauthenticated_user_actor"`

          default: unauthenticated_user_actor

        - `ip_address: string`

        - `user_agent: string`

        - `unauthenticated_email_address: optional string or null`

          format: email

      - `AnthropicActor object`

        - `type: optional "anthropic_actor"`

          default: anthropic_actor

        - `email_address: optional string or null`

          format: email

      - `SystemActor object`

        Automated background processing performed by Anthropic systems, acting
        without a user or customer credential.

        - `type: optional "system_actor"`

          default: system_actor

        - `service: optional string or null`

          Name of the automated process that performed the action, when known.

      - `AgentActor object`

        An agent acting under its own identity rather than a user's.

        - `type: optional "agent_actor"`

          default: agent_actor

        - `agent_id: string`

          The agent's ID, such as "cagt_01HX...".

      - `AdminAPIKeyActor object`

        - `type: optional "admin_api_key_actor"`

          default: admin_api_key_actor

        - `admin_api_key_id: string`

        - `ip_address: string`

        - `user_agent: string`

      - `ServiceAccountActor object`

        - `type: optional "service_account_actor"`

          default: service_account_actor

        - `ip_address: string`

        - `service_account_id: string`

        - `user_agent: string`

      - `ScimDirectorySyncActor object`

        - `type: optional "scim_directory_sync_actor"`

          default: scim_directory_sync_actor

        - `directory_id: string`

        - `workos_event_id: string`

        - `idp_connection_type: optional string or null`

      - `FederatedIdentityActor object`

        A federated external workload authenticated via a verified OIDC token.

        Carries the verified issuer, subject, and audience claims from the
        presented JWT.

        - `type: optional "federated_identity_actor"`

          default: federated_identity_actor

        - `issuer: string`

        - `subject: string`

        - `audience: optional array of string`

        - `ip_address: optional string or null`

        - `user_agent: optional string or null`

      - `FederatedActor object`

        An external identity asserted by a trusted provider — a cloud-provider
        gateway or a customer-registered federation issuer — acting without an
        Anthropic-provisioned account or service account.

        - `type: optional "federated_actor"`

          default: federated_actor

        - `provider: Aws or Azure or Gcp or Oidc`

          - `Aws object`

            Asserting party: the AWS account the organization is bound to.

            - `type: optional "aws"`

              default: aws

            - `account_id: string`

            - `signed_principal: string`

              The AWS-signed ARN of the IAM principal that requested the token.

          - `Azure object`

            Asserting party: the Azure subscription the organization is bound to.

            - `type: optional "azure"`

              default: azure

            - `subscription_id: string`

          - `Gcp object`

            Asserting party: the GCP project the organization is bound to.

            - `type: optional "gcp"`

              default: gcp

            - `project_number: string`

          - `Oidc object`

            Asserting party: a customer-registered OIDC federation issuer.

            - `type: optional "oidc"`

              default: oidc

            - `issuer: optional string or null`

              The federation issuer's URL. Null when the presented credential failed verification.

        - `ip_address: optional string or null`

        - `subject: optional string or null`

          The provider's verified identifier for the caller; its form depends on the provider.

        - `user_agent: optional string or null`

      - `AttestedDeviceActor object`

        An attested mobile device authenticated via Apple App Attest.

        - `type: optional "attested_device_actor"`

          default: attested_device_actor

        - `external_client_id: string`

        - `kid_hash: string`

        - `ip_address: optional string or null`

        - `user_agent: optional string or null`

    - `id: optional string`

      Unique identifier for the activity e.g. 'activity_abcd1234'

    - `created_at: optional string`

      When this activity occurred.

      format: date-time

    - `current_value: optional boolean or null`

      Setting value immediately after this change

    - `organization_id: optional string or null`

      Organization ID this activity is associated with

    - `organization_uuid: optional string or null`

      Organization UUID where the activity occurred. Null when the activity is not tied to an organization (for example, login and logout events or calls to the Compliance API).

    - `previous_value: optional boolean or null`

      Setting value immediately before this change

  - `OrgClaudeCodeDataSharingEnabled object`

    Organization Claude Code data sharing was enabled.

    - `type: optional "org_claude_code_data_sharing_enabled"`

      default: org_claude_code_data_sharing_enabled

    - `actor: APIActor or UserActor or UnauthenticatedUserActor or 9 more`

      - `APIActor object`

        - `type: optional "api_actor"`

          default: api_actor

        - `api_key_id: string`

        - `ip_address: string`

        - `user_agent: string`

      - `UserActor object`

        - `type: optional "user_actor"`

          default: user_actor

        - `email_address: string`

          format: email

        - `ip_address: string`

        - `user_agent: string`

        - `user_id: string`

      - `UnauthenticatedUserActor object`

        - `type: optional "unauthenticated_user_actor"`

          default: unauthenticated_user_actor

        - `ip_address: string`

        - `user_agent: string`

        - `unauthenticated_email_address: optional string or null`

          format: email

      - `AnthropicActor object`

        - `type: optional "anthropic_actor"`

          default: anthropic_actor

        - `email_address: optional string or null`

          format: email

      - `SystemActor object`

        Automated background processing performed by Anthropic systems, acting
        without a user or customer credential.

        - `type: optional "system_actor"`

          default: system_actor

        - `service: optional string or null`

          Name of the automated process that performed the action, when known.

      - `AgentActor object`

        An agent acting under its own identity rather than a user's.

        - `type: optional "agent_actor"`

          default: agent_actor

        - `agent_id: string`

          The agent's ID, such as "cagt_01HX...".

      - `AdminAPIKeyActor object`

        - `type: optional "admin_api_key_actor"`

          default: admin_api_key_actor

        - `admin_api_key_id: string`

        - `ip_address: string`

        - `user_agent: string`

      - `ServiceAccountActor object`

        - `type: optional "service_account_actor"`

          default: service_account_actor

        - `ip_address: string`

        - `service_account_id: string`

        - `user_agent: string`

      - `ScimDirectorySyncActor object`

        - `type: optional "scim_directory_sync_actor"`

          default: scim_directory_sync_actor

        - `directory_id: string`

        - `workos_event_id: string`

        - `idp_connection_type: optional string or null`

      - `FederatedIdentityActor object`

        A federated external workload authenticated via a verified OIDC token.

        Carries the verified issuer, subject, and audience claims from the
        presented JWT.

        - `type: optional "federated_identity_actor"`

          default: federated_identity_actor

        - `issuer: string`

        - `subject: string`

        - `audience: optional array of string`

        - `ip_address: optional string or null`

        - `user_agent: optional string or null`

      - `FederatedActor object`

        An external identity asserted by a trusted provider — a cloud-provider
        gateway or a customer-registered federation issuer — acting without an
        Anthropic-provisioned account or service account.

        - `type: optional "federated_actor"`

          default: federated_actor

        - `provider: Aws or Azure or Gcp or Oidc`

          - `Aws object`

            Asserting party: the AWS account the organization is bound to.

            - `type: optional "aws"`

              default: aws

            - `account_id: string`

            - `signed_principal: string`

              The AWS-signed ARN of the IAM principal that requested the token.

          - `Azure object`

            Asserting party: the Azure subscription the organization is bound to.

            - `type: optional "azure"`

              default: azure

            - `subscription_id: string`

          - `Gcp object`

            Asserting party: the GCP project the organization is bound to.

            - `type: optional "gcp"`

              default: gcp

            - `project_number: string`

          - `Oidc object`

            Asserting party: a customer-registered OIDC federation issuer.

            - `type: optional "oidc"`

              default: oidc

            - `issuer: optional string or null`

              The federation issuer's URL. Null when the presented credential failed verification.

        - `ip_address: optional string or null`

        - `subject: optional string or null`

          The provider's verified identifier for the caller; its form depends on the provider.

        - `user_agent: optional string or null`

      - `AttestedDeviceActor object`

        An attested mobile device authenticated via Apple App Attest.

        - `type: optional "attested_device_actor"`

          default: attested_device_actor

        - `external_client_id: string`

        - `kid_hash: string`

        - `ip_address: optional string or null`

        - `user_agent: optional string or null`

    - `id: optional string`

      Unique identifier for the activity e.g. 'activity_abcd1234'

    - `created_at: optional string`

      When this activity occurred.

      format: date-time

    - `current_value: optional boolean or null`

      Setting value immediately after this change

    - `organization_id: optional string or null`

      Organization ID this activity is associated with

    - `organization_uuid: optional string or null`

      Organization UUID where the activity occurred. Null when the activity is not tied to an organization (for example, login and logout events or calls to the Compliance API).

    - `previous_value: optional boolean or null`

      Setting value immediately before this change

  - `OrgClaudeCodeDesktopDisabled object`

    Organization Claude Code Desktop was disabled.

    - `type: optional "org_claude_code_desktop_disabled"`

      default: org_claude_code_desktop_disabled

    - `actor: APIActor or UserActor or UnauthenticatedUserActor or 9 more`

      - `APIActor object`

        - `type: optional "api_actor"`

          default: api_actor

        - `api_key_id: string`

        - `ip_address: string`

        - `user_agent: string`

      - `UserActor object`

        - `type: optional "user_actor"`

          default: user_actor

        - `email_address: string`

          format: email

        - `ip_address: string`

        - `user_agent: string`

        - `user_id: string`

      - `UnauthenticatedUserActor object`

        - `type: optional "unauthenticated_user_actor"`

          default: unauthenticated_user_actor

        - `ip_address: string`

        - `user_agent: string`

        - `unauthenticated_email_address: optional string or null`

          format: email

      - `AnthropicActor object`

        - `type: optional "anthropic_actor"`

          default: anthropic_actor

        - `email_address: optional string or null`

          format: email

      - `SystemActor object`

        Automated background processing performed by Anthropic systems, acting
        without a user or customer credential.

        - `type: optional "system_actor"`

          default: system_actor

        - `service: optional string or null`

          Name of the automated process that performed the action, when known.

      - `AgentActor object`

        An agent acting under its own identity rather than a user's.

        - `type: optional "agent_actor"`

          default: agent_actor

        - `agent_id: string`

          The agent's ID, such as "cagt_01HX...".

      - `AdminAPIKeyActor object`

        - `type: optional "admin_api_key_actor"`

          default: admin_api_key_actor

        - `admin_api_key_id: string`

        - `ip_address: string`

        - `user_agent: string`

      - `ServiceAccountActor object`

        - `type: optional "service_account_actor"`

          default: service_account_actor

        - `ip_address: string`

        - `service_account_id: string`

        - `user_agent: string`

      - `ScimDirectorySyncActor object`

        - `type: optional "scim_directory_sync_actor"`

          default: scim_directory_sync_actor

        - `directory_id: string`

        - `workos_event_id: string`

        - `idp_connection_type: optional string or null`

      - `FederatedIdentityActor object`

        A federated external workload authenticated via a verified OIDC token.

        Carries the verified issuer, subject, and audience claims from the
        presented JWT.

        - `type: optional "federated_identity_actor"`

          default: federated_identity_actor

        - `issuer: string`

        - `subject: string`

        - `audience: optional array of string`

        - `ip_address: optional string or null`

        - `user_agent: optional string or null`

      - `FederatedActor object`

        An external identity asserted by a trusted provider — a cloud-provider
        gateway or a customer-registered federation issuer — acting without an
        Anthropic-provisioned account or service account.

        - `type: optional "federated_actor"`

          default: federated_actor

        - `provider: Aws or Azure or Gcp or Oidc`

          - `Aws object`

            Asserting party: the AWS account the organization is bound to.

            - `type: optional "aws"`

              default: aws

            - `account_id: string`

            - `signed_principal: string`

              The AWS-signed ARN of the IAM principal that requested the token.

          - `Azure object`

            Asserting party: the Azure subscription the organization is bound to.

            - `type: optional "azure"`

              default: azure

            - `subscription_id: string`

          - `Gcp object`

            Asserting party: the GCP project the organization is bound to.

            - `type: optional "gcp"`

              default: gcp

            - `project_number: string`

          - `Oidc object`

            Asserting party: a customer-registered OIDC federation issuer.

            - `type: optional "oidc"`

              default: oidc

            - `issuer: optional string or null`

              The federation issuer's URL. Null when the presented credential failed verification.

        - `ip_address: optional string or null`

        - `subject: optional string or null`

          The provider's verified identifier for the caller; its form depends on the provider.

        - `user_agent: optional string or null`

      - `AttestedDeviceActor object`

        An attested mobile device authenticated via Apple App Attest.

        - `type: optional "attested_device_actor"`

          default: attested_device_actor

        - `external_client_id: string`

        - `kid_hash: string`

        - `ip_address: optional string or null`

        - `user_agent: optional string or null`

    - `id: optional string`

      Unique identifier for the activity e.g. 'activity_abcd1234'

    - `created_at: optional string`

      When this activity occurred.

      format: date-time

    - `current_value: optional boolean or null`

      Setting value immediately after this change

    - `organization_id: optional string or null`

      Organization ID this activity is associated with

    - `organization_uuid: optional string or null`

      Organization UUID where the activity occurred. Null when the activity is not tied to an organization (for example, login and logout events or calls to the Compliance API).

    - `previous_value: optional boolean or null`

      Setting value immediately before this change

  - `OrgClaudeCodeDesktopEnabled object`

    Organization Claude Code Desktop was enabled.

    - `type: optional "org_claude_code_desktop_enabled"`

      default: org_claude_code_desktop_enabled

    - `actor: APIActor or UserActor or UnauthenticatedUserActor or 9 more`

      - `APIActor object`

        - `type: optional "api_actor"`

          default: api_actor

        - `api_key_id: string`

        - `ip_address: string`

        - `user_agent: string`

      - `UserActor object`

        - `type: optional "user_actor"`

          default: user_actor

        - `email_address: string`

          format: email

        - `ip_address: string`

        - `user_agent: string`

        - `user_id: string`

      - `UnauthenticatedUserActor object`

        - `type: optional "unauthenticated_user_actor"`

          default: unauthenticated_user_actor

        - `ip_address: string`

        - `user_agent: string`

        - `unauthenticated_email_address: optional string or null`

          format: email

      - `AnthropicActor object`

        - `type: optional "anthropic_actor"`

          default: anthropic_actor

        - `email_address: optional string or null`

          format: email

      - `SystemActor object`

        Automated background processing performed by Anthropic systems, acting
        without a user or customer credential.

        - `type: optional "system_actor"`

          default: system_actor

        - `service: optional string or null`

          Name of the automated process that performed the action, when known.

      - `AgentActor object`

        An agent acting under its own identity rather than a user's.

        - `type: optional "agent_actor"`

          default: agent_actor

        - `agent_id: string`

          The agent's ID, such as "cagt_01HX...".

      - `AdminAPIKeyActor object`

        - `type: optional "admin_api_key_actor"`

          default: admin_api_key_actor

        - `admin_api_key_id: string`

        - `ip_address: string`

        - `user_agent: string`

      - `ServiceAccountActor object`

        - `type: optional "service_account_actor"`

          default: service_account_actor

        - `ip_address: string`

        - `service_account_id: string`

        - `user_agent: string`

      - `ScimDirectorySyncActor object`

        - `type: optional "scim_directory_sync_actor"`

          default: scim_directory_sync_actor

        - `directory_id: string`

        - `workos_event_id: string`

        - `idp_connection_type: optional string or null`

      - `FederatedIdentityActor object`

        A federated external workload authenticated via a verified OIDC token.

        Carries the verified issuer, subject, and audience claims from the
        presented JWT.

        - `type: optional "federated_identity_actor"`

          default: federated_identity_actor

        - `issuer: string`

        - `subject: string`

        - `audience: optional array of string`

        - `ip_address: optional string or null`

        - `user_agent: optional string or null`

      - `FederatedActor object`

        An external identity asserted by a trusted provider — a cloud-provider
        gateway or a customer-registered federation issuer — acting without an
        Anthropic-provisioned account or service account.

        - `type: optional "federated_actor"`

          default: federated_actor

        - `provider: Aws or Azure or Gcp or Oidc`

          - `Aws object`

            Asserting party: the AWS account the organization is bound to.

            - `type: optional "aws"`

              default: aws

            - `account_id: string`

            - `signed_principal: string`

              The AWS-signed ARN of the IAM principal that requested the token.

          - `Azure object`

            Asserting party: the Azure subscription the organization is bound to.

            - `type: optional "azure"`

              default: azure

            - `subscription_id: string`

          - `Gcp object`

            Asserting party: the GCP project the organization is bound to.

            - `type: optional "gcp"`

              default: gcp

            - `project_number: string`

          - `Oidc object`

            Asserting party: a customer-registered OIDC federation issuer.

            - `type: optional "oidc"`

              default: oidc

            - `issuer: optional string or null`

              The federation issuer's URL. Null when the presented credential failed verification.

        - `ip_address: optional string or null`

        - `subject: optional string or null`

          The provider's verified identifier for the caller; its form depends on the provider.

        - `user_agent: optional string or null`

      - `AttestedDeviceActor object`

        An attested mobile device authenticated via Apple App Attest.

        - `type: optional "attested_device_actor"`

          default: attested_device_actor

        - `external_client_id: string`

        - `kid_hash: string`

        - `ip_address: optional string or null`

        - `user_agent: optional string or null`

    - `id: optional string`

      Unique identifier for the activity e.g. 'activity_abcd1234'

    - `created_at: optional string`

      When this activity occurred.

      format: date-time

    - `current_value: optional boolean or null`

      Setting value immediately after this change

    - `organization_id: optional string or null`

      Organization ID this activity is associated with

    - `organization_uuid: optional string or null`

      Organization UUID where the activity occurred. Null when the activity is not tied to an organization (for example, login and logout events or calls to the Compliance API).

    - `previous_value: optional boolean or null`

      Setting value immediately before this change

  - `OrgClaudeCodeManagedSettingsAssignmentDeactivated object`

    A group with an assigned Claude Code managed-settings profile was deleted, so the profile no longer applies through that group.

    - `type: optional "org_claude_code_managed_settings_assignment_deactivated"`

      default: org_claude_code_managed_settings_assignment_deactivated

    - `actor: APIActor or UserActor or UnauthenticatedUserActor or 9 more`

      - `APIActor object`

        - `type: optional "api_actor"`

          default: api_actor

        - `api_key_id: string`

        - `ip_address: string`

        - `user_agent: string`

      - `UserActor object`

        - `type: optional "user_actor"`

          default: user_actor

        - `email_address: string`

          format: email

        - `ip_address: string`

        - `user_agent: string`

        - `user_id: string`

      - `UnauthenticatedUserActor object`

        - `type: optional "unauthenticated_user_actor"`

          default: unauthenticated_user_actor

        - `ip_address: string`

        - `user_agent: string`

        - `unauthenticated_email_address: optional string or null`

          format: email

      - `AnthropicActor object`

        - `type: optional "anthropic_actor"`

          default: anthropic_actor

        - `email_address: optional string or null`

          format: email

      - `SystemActor object`

        Automated background processing performed by Anthropic systems, acting
        without a user or customer credential.

        - `type: optional "system_actor"`

          default: system_actor

        - `service: optional string or null`

          Name of the automated process that performed the action, when known.

      - `AgentActor object`

        An agent acting under its own identity rather than a user's.

        - `type: optional "agent_actor"`

          default: agent_actor

        - `agent_id: string`

          The agent's ID, such as "cagt_01HX...".

      - `AdminAPIKeyActor object`

        - `type: optional "admin_api_key_actor"`

          default: admin_api_key_actor

        - `admin_api_key_id: string`

        - `ip_address: string`

        - `user_agent: string`

      - `ServiceAccountActor object`

        - `type: optional "service_account_actor"`

          default: service_account_actor

        - `ip_address: string`

        - `service_account_id: string`

        - `user_agent: string`

      - `ScimDirectorySyncActor object`

        - `type: optional "scim_directory_sync_actor"`

          default: scim_directory_sync_actor

        - `directory_id: string`

        - `workos_event_id: string`

        - `idp_connection_type: optional string or null`

      - `FederatedIdentityActor object`

        A federated external workload authenticated via a verified OIDC token.

        Carries the verified issuer, subject, and audience claims from the
        presented JWT.

        - `type: optional "federated_identity_actor"`

          default: federated_identity_actor

        - `issuer: string`

        - `subject: string`

        - `audience: optional array of string`

        - `ip_address: optional string or null`

        - `user_agent: optional string or null`

      - `FederatedActor object`

        An external identity asserted by a trusted provider — a cloud-provider
        gateway or a customer-registered federation issuer — acting without an
        Anthropic-provisioned account or service account.

        - `type: optional "federated_actor"`

          default: federated_actor

        - `provider: Aws or Azure or Gcp or Oidc`

          - `Aws object`

            Asserting party: the AWS account the organization is bound to.

            - `type: optional "aws"`

              default: aws

            - `account_id: string`

            - `signed_principal: string`

              The AWS-signed ARN of the IAM principal that requested the token.

          - `Azure object`

            Asserting party: the Azure subscription the organization is bound to.

            - `type: optional "azure"`

              default: azure

            - `subscription_id: string`

          - `Gcp object`

            Asserting party: the GCP project the organization is bound to.

            - `type: optional "gcp"`

              default: gcp

            - `project_number: string`

          - `Oidc object`

            Asserting party: a customer-registered OIDC federation issuer.

            - `type: optional "oidc"`

              default: oidc

            - `issuer: optional string or null`

              The federation issuer's URL. Null when the presented credential failed verification.

        - `ip_address: optional string or null`

        - `subject: optional string or null`

          The provider's verified identifier for the caller; its form depends on the provider.

        - `user_agent: optional string or null`

      - `AttestedDeviceActor object`

        An attested mobile device authenticated via Apple App Attest.

        - `type: optional "attested_device_actor"`

          default: attested_device_actor

        - `external_client_id: string`

        - `kid_hash: string`

        - `ip_address: optional string or null`

        - `user_agent: optional string or null`

    - `group_id: string`

      Tagged ID (rbac_group_...) of the deleted group.

    - `profile_id: string`

      Tagged ID (cmsp_...) of the profile that was assigned to the group.

    - `id: optional string`

      Unique identifier for the activity e.g. 'activity_abcd1234'

    - `created_at: optional string`

      When this activity occurred.

      format: date-time

    - `organization_id: optional string or null`

      Organization ID this activity is associated with

    - `organization_uuid: optional string or null`

      Organization UUID where the activity occurred. Null when the activity is not tied to an organization (for example, login and logout events or calls to the Compliance API).

    - `rank: optional number or null`

      The group's place in the ranked list of assignments, where 0 is first.

  - `OrgClaudeCodeManagedSettingsAssignmentsUpdated object`

    The organization's Claude Code group-based managed-settings assignment list was replaced: the ranked mapping of user groups to settings profiles, and the optional catch-all profile for users in no listed group.

    - `type: optional "org_claude_code_managed_settings_assignments_updated"`

      default: org_claude_code_managed_settings_assignments_updated

    - `actor: APIActor or UserActor or UnauthenticatedUserActor or 9 more`

      - `APIActor object`

        - `type: optional "api_actor"`

          default: api_actor

        - `api_key_id: string`

        - `ip_address: string`

        - `user_agent: string`

      - `UserActor object`

        - `type: optional "user_actor"`

          default: user_actor

        - `email_address: string`

          format: email

        - `ip_address: string`

        - `user_agent: string`

        - `user_id: string`

      - `UnauthenticatedUserActor object`

        - `type: optional "unauthenticated_user_actor"`

          default: unauthenticated_user_actor

        - `ip_address: string`

        - `user_agent: string`

        - `unauthenticated_email_address: optional string or null`

          format: email

      - `AnthropicActor object`

        - `type: optional "anthropic_actor"`

          default: anthropic_actor

        - `email_address: optional string or null`

          format: email

      - `SystemActor object`

        Automated background processing performed by Anthropic systems, acting
        without a user or customer credential.

        - `type: optional "system_actor"`

          default: system_actor

        - `service: optional string or null`

          Name of the automated process that performed the action, when known.

      - `AgentActor object`

        An agent acting under its own identity rather than a user's.

        - `type: optional "agent_actor"`

          default: agent_actor

        - `agent_id: string`

          The agent's ID, such as "cagt_01HX...".

      - `AdminAPIKeyActor object`

        - `type: optional "admin_api_key_actor"`

          default: admin_api_key_actor

        - `admin_api_key_id: string`

        - `ip_address: string`

        - `user_agent: string`

      - `ServiceAccountActor object`

        - `type: optional "service_account_actor"`

          default: service_account_actor

        - `ip_address: string`

        - `service_account_id: string`

        - `user_agent: string`

      - `ScimDirectorySyncActor object`

        - `type: optional "scim_directory_sync_actor"`

          default: scim_directory_sync_actor

        - `directory_id: string`

        - `workos_event_id: string`

        - `idp_connection_type: optional string or null`

      - `FederatedIdentityActor object`

        A federated external workload authenticated via a verified OIDC token.

        Carries the verified issuer, subject, and audience claims from the
        presented JWT.

        - `type: optional "federated_identity_actor"`

          default: federated_identity_actor

        - `issuer: string`

        - `subject: string`

        - `audience: optional array of string`

        - `ip_address: optional string or null`

        - `user_agent: optional string or null`

      - `FederatedActor object`

        An external identity asserted by a trusted provider — a cloud-provider
        gateway or a customer-registered federation issuer — acting without an
        Anthropic-provisioned account or service account.

        - `type: optional "federated_actor"`

          default: federated_actor

        - `provider: Aws or Azure or Gcp or Oidc`

          - `Aws object`

            Asserting party: the AWS account the organization is bound to.

            - `type: optional "aws"`

              default: aws

            - `account_id: string`

            - `signed_principal: string`

              The AWS-signed ARN of the IAM principal that requested the token.

          - `Azure object`

            Asserting party: the Azure subscription the organization is bound to.

            - `type: optional "azure"`

              default: azure

            - `subscription_id: string`

          - `Gcp object`

            Asserting party: the GCP project the organization is bound to.

            - `type: optional "gcp"`

              default: gcp

            - `project_number: string`

          - `Oidc object`

            Asserting party: a customer-registered OIDC federation issuer.

            - `type: optional "oidc"`

              default: oidc

            - `issuer: optional string or null`

              The federation issuer's URL. Null when the presented credential failed verification.

        - `ip_address: optional string or null`

        - `subject: optional string or null`

          The provider's verified identifier for the caller; its form depends on the provider.

        - `user_agent: optional string or null`

      - `AttestedDeviceActor object`

        An attested mobile device authenticated via Apple App Attest.

        - `type: optional "attested_device_actor"`

          default: attested_device_actor

        - `external_client_id: string`

        - `kid_hash: string`

        - `ip_address: optional string or null`

        - `user_agent: optional string or null`

    - `id: optional string`

      Unique identifier for the activity e.g. 'activity_abcd1234'

    - `catch_all_profile_id: optional string or null`

      Tagged ID (cmsp_...) of the profile applied to users in no listed group; unset when the list has no catch-all.

    - `created_at: optional string`

      When this activity occurred.

      format: date-time

    - `current_list_etag: optional string or null`

      The assignment list's version tag immediately after this change.

    - `organization_id: optional string or null`

      Organization ID this activity is associated with

    - `organization_uuid: optional string or null`

      Organization UUID where the activity occurred. Null when the activity is not tied to an organization (for example, login and logout events or calls to the Compliance API).

    - `previous_list_etag: optional string or null`

      The assignment list's version tag immediately before this change.

    - `ranked: optional array of object`

      The new ranked list, in rank order.

      - `group_id: string`

        Tagged ID (rbac_group_...) of the user group.

      - `profile_id: string`

        Tagged ID (cmsp_...) of the settings profile.

  - `OrgClaudeCodeManagedSettingsModeUpdated object`

    The organization's Claude Code managed-settings serving mode was switched between the single organization-wide settings document and group-based profiles.

    - `type: optional "org_claude_code_managed_settings_mode_updated"`

      default: org_claude_code_managed_settings_mode_updated

    - `actor: APIActor or UserActor or UnauthenticatedUserActor or 9 more`

      - `APIActor object`

        - `type: optional "api_actor"`

          default: api_actor

        - `api_key_id: string`

        - `ip_address: string`

        - `user_agent: string`

      - `UserActor object`

        - `type: optional "user_actor"`

          default: user_actor

        - `email_address: string`

          format: email

        - `ip_address: string`

        - `user_agent: string`

        - `user_id: string`

      - `UnauthenticatedUserActor object`

        - `type: optional "unauthenticated_user_actor"`

          default: unauthenticated_user_actor

        - `ip_address: string`

        - `user_agent: string`

        - `unauthenticated_email_address: optional string or null`

          format: email

      - `AnthropicActor object`

        - `type: optional "anthropic_actor"`

          default: anthropic_actor

        - `email_address: optional string or null`

          format: email

      - `SystemActor object`

        Automated background processing performed by Anthropic systems, acting
        without a user or customer credential.

        - `type: optional "system_actor"`

          default: system_actor

        - `service: optional string or null`

          Name of the automated process that performed the action, when known.

      - `AgentActor object`

        An agent acting under its own identity rather than a user's.

        - `type: optional "agent_actor"`

          default: agent_actor

        - `agent_id: string`

          The agent's ID, such as "cagt_01HX...".

      - `AdminAPIKeyActor object`

        - `type: optional "admin_api_key_actor"`

          default: admin_api_key_actor

        - `admin_api_key_id: string`

        - `ip_address: string`

        - `user_agent: string`

      - `ServiceAccountActor object`

        - `type: optional "service_account_actor"`

          default: service_account_actor

        - `ip_address: string`

        - `service_account_id: string`

        - `user_agent: string`

      - `ScimDirectorySyncActor object`

        - `type: optional "scim_directory_sync_actor"`

          default: scim_directory_sync_actor

        - `directory_id: string`

        - `workos_event_id: string`

        - `idp_connection_type: optional string or null`

      - `FederatedIdentityActor object`

        A federated external workload authenticated via a verified OIDC token.

        Carries the verified issuer, subject, and audience claims from the
        presented JWT.

        - `type: optional "federated_identity_actor"`

          default: federated_identity_actor

        - `issuer: string`

        - `subject: string`

        - `audience: optional array of string`

        - `ip_address: optional string or null`

        - `user_agent: optional string or null`

      - `FederatedActor object`

        An external identity asserted by a trusted provider — a cloud-provider
        gateway or a customer-registered federation issuer — acting without an
        Anthropic-provisioned account or service account.

        - `type: optional "federated_actor"`

          default: federated_actor

        - `provider: Aws or Azure or Gcp or Oidc`

          - `Aws object`

            Asserting party: the AWS account the organization is bound to.

            - `type: optional "aws"`

              default: aws

            - `account_id: string`

            - `signed_principal: string`

              The AWS-signed ARN of the IAM principal that requested the token.

          - `Azure object`

            Asserting party: the Azure subscription the organization is bound to.

            - `type: optional "azure"`

              default: azure

            - `subscription_id: string`

          - `Gcp object`

            Asserting party: the GCP project the organization is bound to.

            - `type: optional "gcp"`

              default: gcp

            - `project_number: string`

          - `Oidc object`

            Asserting party: a customer-registered OIDC federation issuer.

            - `type: optional "oidc"`

              default: oidc

            - `issuer: optional string or null`

              The federation issuer's URL. Null when the presented credential failed verification.

        - `ip_address: optional string or null`

        - `subject: optional string or null`

          The provider's verified identifier for the caller; its form depends on the provider.

        - `user_agent: optional string or null`

      - `AttestedDeviceActor object`

        An attested mobile device authenticated via Apple App Attest.

        - `type: optional "attested_device_actor"`

          default: attested_device_actor

        - `external_client_id: string`

        - `kid_hash: string`

        - `ip_address: optional string or null`

        - `user_agent: optional string or null`

    - `current_mode: "group_based" or "org_level" or "unspecified"`

      The serving mode immediately after this change.

      - `"group_based"`

      - `"org_level"`

      - `"unspecified"`

    - `previous_mode: "group_based" or "org_level" or "unspecified"`

      The serving mode immediately before this change.

      - `"group_based"`

      - `"org_level"`

      - `"unspecified"`

    - `id: optional string`

      Unique identifier for the activity e.g. 'activity_abcd1234'

    - `created_at: optional string`

      When this activity occurred.

      format: date-time

    - `organization_id: optional string or null`

      Organization ID this activity is associated with

    - `organization_uuid: optional string or null`

      Organization UUID where the activity occurred. Null when the activity is not tied to an organization (for example, login and logout events or calls to the Compliance API).

  - `OrgClaudeCodeManagedSettingsProfileCreated object`

    A Claude Code managed-settings profile was created for the organization. Profile contents are referenced by identifier and version; the settings document itself is not part of the activity record.

    - `type: optional "org_claude_code_managed_settings_profile_created"`

      default: org_claude_code_managed_settings_profile_created

    - `actor: APIActor or UserActor or UnauthenticatedUserActor or 9 more`

      - `APIActor object`

        - `type: optional "api_actor"`

          default: api_actor

        - `api_key_id: string`

        - `ip_address: string`

        - `user_agent: string`

      - `UserActor object`

        - `type: optional "user_actor"`

          default: user_actor

        - `email_address: string`

          format: email

        - `ip_address: string`

        - `user_agent: string`

        - `user_id: string`

      - `UnauthenticatedUserActor object`

        - `type: optional "unauthenticated_user_actor"`

          default: unauthenticated_user_actor

        - `ip_address: string`

        - `user_agent: string`

        - `unauthenticated_email_address: optional string or null`

          format: email

      - `AnthropicActor object`

        - `type: optional "anthropic_actor"`

          default: anthropic_actor

        - `email_address: optional string or null`

          format: email

      - `SystemActor object`

        Automated background processing performed by Anthropic systems, acting
        without a user or customer credential.

        - `type: optional "system_actor"`

          default: system_actor

        - `service: optional string or null`

          Name of the automated process that performed the action, when known.

      - `AgentActor object`

        An agent acting under its own identity rather than a user's.

        - `type: optional "agent_actor"`

          default: agent_actor

        - `agent_id: string`

          The agent's ID, such as "cagt_01HX...".

      - `AdminAPIKeyActor object`

        - `type: optional "admin_api_key_actor"`

          default: admin_api_key_actor

        - `admin_api_key_id: string`

        - `ip_address: string`

        - `user_agent: string`

      - `ServiceAccountActor object`

        - `type: optional "service_account_actor"`

          default: service_account_actor

        - `ip_address: string`

        - `service_account_id: string`

        - `user_agent: string`

      - `ScimDirectorySyncActor object`

        - `type: optional "scim_directory_sync_actor"`

          default: scim_directory_sync_actor

        - `directory_id: string`

        - `workos_event_id: string`

        - `idp_connection_type: optional string or null`

      - `FederatedIdentityActor object`

        A federated external workload authenticated via a verified OIDC token.

        Carries the verified issuer, subject, and audience claims from the
        presented JWT.

        - `type: optional "federated_identity_actor"`

          default: federated_identity_actor

        - `issuer: string`

        - `subject: string`

        - `audience: optional array of string`

        - `ip_address: optional string or null`

        - `user_agent: optional string or null`

      - `FederatedActor object`

        An external identity asserted by a trusted provider — a cloud-provider
        gateway or a customer-registered federation issuer — acting without an
        Anthropic-provisioned account or service account.

        - `type: optional "federated_actor"`

          default: federated_actor

        - `provider: Aws or Azure or Gcp or Oidc`

          - `Aws object`

            Asserting party: the AWS account the organization is bound to.

            - `type: optional "aws"`

              default: aws

            - `account_id: string`

            - `signed_principal: string`

              The AWS-signed ARN of the IAM principal that requested the token.

          - `Azure object`

            Asserting party: the Azure subscription the organization is bound to.

            - `type: optional "azure"`

              default: azure

            - `subscription_id: string`

          - `Gcp object`

            Asserting party: the GCP project the organization is bound to.

            - `type: optional "gcp"`

              default: gcp

            - `project_number: string`

          - `Oidc object`

            Asserting party: a customer-registered OIDC federation issuer.

            - `type: optional "oidc"`

              default: oidc

            - `issuer: optional string or null`

              The federation issuer's URL. Null when the presented credential failed verification.

        - `ip_address: optional string or null`

        - `subject: optional string or null`

          The provider's verified identifier for the caller; its form depends on the provider.

        - `user_agent: optional string or null`

      - `AttestedDeviceActor object`

        An attested mobile device authenticated via Apple App Attest.

        - `type: optional "attested_device_actor"`

          default: attested_device_actor

        - `external_client_id: string`

        - `kid_hash: string`

        - `ip_address: optional string or null`

        - `user_agent: optional string or null`

    - `current_version: number`

      The profile's initial version number.

    - `profile_id: string`

      Tagged ID (cmsp_...) of the created profile.

    - `id: optional string`

      Unique identifier for the activity e.g. 'activity_abcd1234'

    - `attestations: optional array of object`

      Legal attestations given with this change, such as "safe_for_phi"; empty when the request carried none.

      - `type: string`

        Attestation type, such as "safe_for_phi" (acceptance of the HIPAA notice shown for the change).

      - `content_hash: string`

        Digest of the legal text that was accepted, identifying its version, as the actor's client reported it (not verified against a known document).

    - `created_at: optional string`

      When this activity occurred.

      format: date-time

    - `organization_id: optional string or null`

      Organization ID this activity is associated with

    - `organization_uuid: optional string or null`

      Organization UUID where the activity occurred. Null when the activity is not tied to an organization (for example, login and logout events or calls to the Compliance API).

  - `OrgClaudeCodeManagedSettingsProfileDeleted object`

    A Claude Code managed-settings profile was deleted.

    - `type: optional "org_claude_code_managed_settings_profile_deleted"`

      default: org_claude_code_managed_settings_profile_deleted

    - `actor: APIActor or UserActor or UnauthenticatedUserActor or 9 more`

      - `APIActor object`

        - `type: optional "api_actor"`

          default: api_actor

        - `api_key_id: string`

        - `ip_address: string`

        - `user_agent: string`

      - `UserActor object`

        - `type: optional "user_actor"`

          default: user_actor

        - `email_address: string`

          format: email

        - `ip_address: string`

        - `user_agent: string`

        - `user_id: string`

      - `UnauthenticatedUserActor object`

        - `type: optional "unauthenticated_user_actor"`

          default: unauthenticated_user_actor

        - `ip_address: string`

        - `user_agent: string`

        - `unauthenticated_email_address: optional string or null`

          format: email

      - `AnthropicActor object`

        - `type: optional "anthropic_actor"`

          default: anthropic_actor

        - `email_address: optional string or null`

          format: email

      - `SystemActor object`

        Automated background processing performed by Anthropic systems, acting
        without a user or customer credential.

        - `type: optional "system_actor"`

          default: system_actor

        - `service: optional string or null`

          Name of the automated process that performed the action, when known.

      - `AgentActor object`

        An agent acting under its own identity rather than a user's.

        - `type: optional "agent_actor"`

          default: agent_actor

        - `agent_id: string`

          The agent's ID, such as "cagt_01HX...".

      - `AdminAPIKeyActor object`

        - `type: optional "admin_api_key_actor"`

          default: admin_api_key_actor

        - `admin_api_key_id: string`

        - `ip_address: string`

        - `user_agent: string`

      - `ServiceAccountActor object`

        - `type: optional "service_account_actor"`

          default: service_account_actor

        - `ip_address: string`

        - `service_account_id: string`

        - `user_agent: string`

      - `ScimDirectorySyncActor object`

        - `type: optional "scim_directory_sync_actor"`

          default: scim_directory_sync_actor

        - `directory_id: string`

        - `workos_event_id: string`

        - `idp_connection_type: optional string or null`

      - `FederatedIdentityActor object`

        A federated external workload authenticated via a verified OIDC token.

        Carries the verified issuer, subject, and audience claims from the
        presented JWT.

        - `type: optional "federated_identity_actor"`

          default: federated_identity_actor

        - `issuer: string`

        - `subject: string`

        - `audience: optional array of string`

        - `ip_address: optional string or null`

        - `user_agent: optional string or null`

      - `FederatedActor object`

        An external identity asserted by a trusted provider — a cloud-provider
        gateway or a customer-registered federation issuer — acting without an
        Anthropic-provisioned account or service account.

        - `type: optional "federated_actor"`

          default: federated_actor

        - `provider: Aws or Azure or Gcp or Oidc`

          - `Aws object`

            Asserting party: the AWS account the organization is bound to.

            - `type: optional "aws"`

              default: aws

            - `account_id: string`

            - `signed_principal: string`

              The AWS-signed ARN of the IAM principal that requested the token.

          - `Azure object`

            Asserting party: the Azure subscription the organization is bound to.

            - `type: optional "azure"`

              default: azure

            - `subscription_id: string`

          - `Gcp object`

            Asserting party: the GCP project the organization is bound to.

            - `type: optional "gcp"`

              default: gcp

            - `project_number: string`

          - `Oidc object`

            Asserting party: a customer-registered OIDC federation issuer.

            - `type: optional "oidc"`

              default: oidc

            - `issuer: optional string or null`

              The federation issuer's URL. Null when the presented credential failed verification.

        - `ip_address: optional string or null`

        - `subject: optional string or null`

          The provider's verified identifier for the caller; its form depends on the provider.

        - `user_agent: optional string or null`

      - `AttestedDeviceActor object`

        An attested mobile device authenticated via Apple App Attest.

        - `type: optional "attested_device_actor"`

          default: attested_device_actor

        - `external_client_id: string`

        - `kid_hash: string`

        - `ip_address: optional string or null`

        - `user_agent: optional string or null`

    - `current_version: number`

      The version number the deletion recorded.

    - `previous_version: number`

      The profile's last live version number before the deletion.

    - `profile_id: string`

      Tagged ID (cmsp_...) of the deleted profile.

    - `id: optional string`

      Unique identifier for the activity e.g. 'activity_abcd1234'

    - `created_at: optional string`

      When this activity occurred.

      format: date-time

    - `organization_id: optional string or null`

      Organization ID this activity is associated with

    - `organization_uuid: optional string or null`

      Organization UUID where the activity occurred. Null when the activity is not tied to an organization (for example, login and logout events or calls to the Compliance API).

  - `OrgClaudeCodeManagedSettingsProfileUpdated object`

    A Claude Code managed-settings profile was updated (renamed, or its settings document replaced). Profile contents are referenced by identifier and version; the settings document itself is not part of the activity record.

    - `type: optional "org_claude_code_managed_settings_profile_updated"`

      default: org_claude_code_managed_settings_profile_updated

    - `actor: APIActor or UserActor or UnauthenticatedUserActor or 9 more`

      - `APIActor object`

        - `type: optional "api_actor"`

          default: api_actor

        - `api_key_id: string`

        - `ip_address: string`

        - `user_agent: string`

      - `UserActor object`

        - `type: optional "user_actor"`

          default: user_actor

        - `email_address: string`

          format: email

        - `ip_address: string`

        - `user_agent: string`

        - `user_id: string`

      - `UnauthenticatedUserActor object`

        - `type: optional "unauthenticated_user_actor"`

          default: unauthenticated_user_actor

        - `ip_address: string`

        - `user_agent: string`

        - `unauthenticated_email_address: optional string or null`

          format: email

      - `AnthropicActor object`

        - `type: optional "anthropic_actor"`

          default: anthropic_actor

        - `email_address: optional string or null`

          format: email

      - `SystemActor object`

        Automated background processing performed by Anthropic systems, acting
        without a user or customer credential.

        - `type: optional "system_actor"`

          default: system_actor

        - `service: optional string or null`

          Name of the automated process that performed the action, when known.

      - `AgentActor object`

        An agent acting under its own identity rather than a user's.

        - `type: optional "agent_actor"`

          default: agent_actor

        - `agent_id: string`

          The agent's ID, such as "cagt_01HX...".

      - `AdminAPIKeyActor object`

        - `type: optional "admin_api_key_actor"`

          default: admin_api_key_actor

        - `admin_api_key_id: string`

        - `ip_address: string`

        - `user_agent: string`

      - `ServiceAccountActor object`

        - `type: optional "service_account_actor"`

          default: service_account_actor

        - `ip_address: string`

        - `service_account_id: string`

        - `user_agent: string`

      - `ScimDirectorySyncActor object`

        - `type: optional "scim_directory_sync_actor"`

          default: scim_directory_sync_actor

        - `directory_id: string`

        - `workos_event_id: string`

        - `idp_connection_type: optional string or null`

      - `FederatedIdentityActor object`

        A federated external workload authenticated via a verified OIDC token.

        Carries the verified issuer, subject, and audience claims from the
        presented JWT.

        - `type: optional "federated_identity_actor"`

          default: federated_identity_actor

        - `issuer: string`

        - `subject: string`

        - `audience: optional array of string`

        - `ip_address: optional string or null`

        - `user_agent: optional string or null`

      - `FederatedActor object`

        An external identity asserted by a trusted provider — a cloud-provider
        gateway or a customer-registered federation issuer — acting without an
        Anthropic-provisioned account or service account.

        - `type: optional "federated_actor"`

          default: federated_actor

        - `provider: Aws or Azure or Gcp or Oidc`

          - `Aws object`

            Asserting party: the AWS account the organization is bound to.

            - `type: optional "aws"`

              default: aws

            - `account_id: string`

            - `signed_principal: string`

              The AWS-signed ARN of the IAM principal that requested the token.

          - `Azure object`

            Asserting party: the Azure subscription the organization is bound to.

            - `type: optional "azure"`

              default: azure

            - `subscription_id: string`

          - `Gcp object`

            Asserting party: the GCP project the organization is bound to.

            - `type: optional "gcp"`

              default: gcp

            - `project_number: string`

          - `Oidc object`

            Asserting party: a customer-registered OIDC federation issuer.

            - `type: optional "oidc"`

              default: oidc

            - `issuer: optional string or null`

              The federation issuer's URL. Null when the presented credential failed verification.

        - `ip_address: optional string or null`

        - `subject: optional string or null`

          The provider's verified identifier for the caller; its form depends on the provider.

        - `user_agent: optional string or null`

      - `AttestedDeviceActor object`

        An attested mobile device authenticated via Apple App Attest.

        - `type: optional "attested_device_actor"`

          default: attested_device_actor

        - `external_client_id: string`

        - `kid_hash: string`

        - `ip_address: optional string or null`

        - `user_agent: optional string or null`

    - `current_version: number`

      The profile's version number immediately after this change.

    - `previous_version: number`

      The profile's version number immediately before this change.

    - `profile_id: string`

      Tagged ID (cmsp_...) of the updated profile.

    - `id: optional string`

      Unique identifier for the activity e.g. 'activity_abcd1234'

    - `attestations: optional array of object`

      Legal attestations given with this change, such as "safe_for_phi"; empty when the request carried none.

      - `type: string`

        Attestation type, such as "safe_for_phi" (acceptance of the HIPAA notice shown for the change).

      - `content_hash: string`

        Digest of the legal text that was accepted, identifying its version, as the actor's client reported it (not verified against a known document).

    - `created_at: optional string`

      When this activity occurred.

      format: date-time

    - `organization_id: optional string or null`

      Organization ID this activity is associated with

    - `organization_uuid: optional string or null`

      Organization UUID where the activity occurred. Null when the activity is not tied to an organization (for example, login and logout events or calls to the Compliance API).

    - `updated_fields: optional array of string`

      Which fields the update carried: "name", "settings", or both. A field written with its existing value is still listed; this records what the request wrote, not a value diff.

  - `OrgClaudeCodeZeroDataRetentionDisabled object`

    A primary owner disabled zero data retention for Claude Code, so Claude Code content is retained according to the organization's data retention settings.

    - `type: optional "org_claude_code_zero_data_retention_disabled"`

      default: org_claude_code_zero_data_retention_disabled

    - `actor: APIActor or UserActor or UnauthenticatedUserActor or 9 more`

      - `APIActor object`

        - `type: optional "api_actor"`

          default: api_actor

        - `api_key_id: string`

        - `ip_address: string`

        - `user_agent: string`

      - `UserActor object`

        - `type: optional "user_actor"`

          default: user_actor

        - `email_address: string`

          format: email

        - `ip_address: string`

        - `user_agent: string`

        - `user_id: string`

      - `UnauthenticatedUserActor object`

        - `type: optional "unauthenticated_user_actor"`

          default: unauthenticated_user_actor

        - `ip_address: string`

        - `user_agent: string`

        - `unauthenticated_email_address: optional string or null`

          format: email

      - `AnthropicActor object`

        - `type: optional "anthropic_actor"`

          default: anthropic_actor

        - `email_address: optional string or null`

          format: email

      - `SystemActor object`

        Automated background processing performed by Anthropic systems, acting
        without a user or customer credential.

        - `type: optional "system_actor"`

          default: system_actor

        - `service: optional string or null`

          Name of the automated process that performed the action, when known.

      - `AgentActor object`

        An agent acting under its own identity rather than a user's.

        - `type: optional "agent_actor"`

          default: agent_actor

        - `agent_id: string`

          The agent's ID, such as "cagt_01HX...".

      - `AdminAPIKeyActor object`

        - `type: optional "admin_api_key_actor"`

          default: admin_api_key_actor

        - `admin_api_key_id: string`

        - `ip_address: string`

        - `user_agent: string`

      - `ServiceAccountActor object`

        - `type: optional "service_account_actor"`

          default: service_account_actor

        - `ip_address: string`

        - `service_account_id: string`

        - `user_agent: string`

      - `ScimDirectorySyncActor object`

        - `type: optional "scim_directory_sync_actor"`

          default: scim_directory_sync_actor

        - `directory_id: string`

        - `workos_event_id: string`

        - `idp_connection_type: optional string or null`

      - `FederatedIdentityActor object`

        A federated external workload authenticated via a verified OIDC token.

        Carries the verified issuer, subject, and audience claims from the
        presented JWT.

        - `type: optional "federated_identity_actor"`

          default: federated_identity_actor

        - `issuer: string`

        - `subject: string`

        - `audience: optional array of string`

        - `ip_address: optional string or null`

        - `user_agent: optional string or null`

      - `FederatedActor object`

        An external identity asserted by a trusted provider — a cloud-provider
        gateway or a customer-registered federation issuer — acting without an
        Anthropic-provisioned account or service account.

        - `type: optional "federated_actor"`

          default: federated_actor

        - `provider: Aws or Azure or Gcp or Oidc`

          - `Aws object`

            Asserting party: the AWS account the organization is bound to.

            - `type: optional "aws"`

              default: aws

            - `account_id: string`

            - `signed_principal: string`

              The AWS-signed ARN of the IAM principal that requested the token.

          - `Azure object`

            Asserting party: the Azure subscription the organization is bound to.

            - `type: optional "azure"`

              default: azure

            - `subscription_id: string`

          - `Gcp object`

            Asserting party: the GCP project the organization is bound to.

            - `type: optional "gcp"`

              default: gcp

            - `project_number: string`

          - `Oidc object`

            Asserting party: a customer-registered OIDC federation issuer.

            - `type: optional "oidc"`

              default: oidc

            - `issuer: optional string or null`

              The federation issuer's URL. Null when the presented credential failed verification.

        - `ip_address: optional string or null`

        - `subject: optional string or null`

          The provider's verified identifier for the caller; its form depends on the provider.

        - `user_agent: optional string or null`

      - `AttestedDeviceActor object`

        An attested mobile device authenticated via Apple App Attest.

        - `type: optional "attested_device_actor"`

          default: attested_device_actor

        - `external_client_id: string`

        - `kid_hash: string`

        - `ip_address: optional string or null`

        - `user_agent: optional string or null`

    - `id: optional string`

      Unique identifier for the activity e.g. 'activity_abcd1234'

    - `created_at: optional string`

      When this activity occurred.

      format: date-time

    - `organization_id: optional string or null`

      Organization ID this activity is associated with

    - `organization_uuid: optional string or null`

      Organization UUID where the activity occurred. Null when the activity is not tied to an organization (for example, login and logout events or calls to the Compliance API).

  - `OrgComplianceAPISettingsUpdated object`

    Organization compliance API settings were updated.

    - `type: optional "org_compliance_api_settings_updated"`

      default: org_compliance_api_settings_updated

    - `actor: APIActor or UserActor or UnauthenticatedUserActor or 9 more`

      - `APIActor object`

        - `type: optional "api_actor"`

          default: api_actor

        - `api_key_id: string`

        - `ip_address: string`

        - `user_agent: string`

      - `UserActor object`

        - `type: optional "user_actor"`

          default: user_actor

        - `email_address: string`

          format: email

        - `ip_address: string`

        - `user_agent: string`

        - `user_id: string`

      - `UnauthenticatedUserActor object`

        - `type: optional "unauthenticated_user_actor"`

          default: unauthenticated_user_actor

        - `ip_address: string`

        - `user_agent: string`

        - `unauthenticated_email_address: optional string or null`

          format: email

      - `AnthropicActor object`

        - `type: optional "anthropic_actor"`

          default: anthropic_actor

        - `email_address: optional string or null`

          format: email

      - `SystemActor object`

        Automated background processing performed by Anthropic systems, acting
        without a user or customer credential.

        - `type: optional "system_actor"`

          default: system_actor

        - `service: optional string or null`

          Name of the automated process that performed the action, when known.

      - `AgentActor object`

        An agent acting under its own identity rather than a user's.

        - `type: optional "agent_actor"`

          default: agent_actor

        - `agent_id: string`

          The agent's ID, such as "cagt_01HX...".

      - `AdminAPIKeyActor object`

        - `type: optional "admin_api_key_actor"`

          default: admin_api_key_actor

        - `admin_api_key_id: string`

        - `ip_address: string`

        - `user_agent: string`

      - `ServiceAccountActor object`

        - `type: optional "service_account_actor"`

          default: service_account_actor

        - `ip_address: string`

        - `service_account_id: string`

        - `user_agent: string`

      - `ScimDirectorySyncActor object`

        - `type: optional "scim_directory_sync_actor"`

          default: scim_directory_sync_actor

        - `directory_id: string`

        - `workos_event_id: string`

        - `idp_connection_type: optional string or null`

      - `FederatedIdentityActor object`

        A federated external workload authenticated via a verified OIDC token.

        Carries the verified issuer, subject, and audience claims from the
        presented JWT.

        - `type: optional "federated_identity_actor"`

          default: federated_identity_actor

        - `issuer: string`

        - `subject: string`

        - `audience: optional array of string`

        - `ip_address: optional string or null`

        - `user_agent: optional string or null`

      - `FederatedActor object`

        An external identity asserted by a trusted provider — a cloud-provider
        gateway or a customer-registered federation issuer — acting without an
        Anthropic-provisioned account or service account.

        - `type: optional "federated_actor"`

          default: federated_actor

        - `provider: Aws or Azure or Gcp or Oidc`

          - `Aws object`

            Asserting party: the AWS account the organization is bound to.

            - `type: optional "aws"`

              default: aws

            - `account_id: string`

            - `signed_principal: string`

              The AWS-signed ARN of the IAM principal that requested the token.

          - `Azure object`

            Asserting party: the Azure subscription the organization is bound to.

            - `type: optional "azure"`

              default: azure

            - `subscription_id: string`

          - `Gcp object`

            Asserting party: the GCP project the organization is bound to.

            - `type: optional "gcp"`

              default: gcp

            - `project_number: string`

          - `Oidc object`

            Asserting party: a customer-registered OIDC federation issuer.

            - `type: optional "oidc"`

              default: oidc

            - `issuer: optional string or null`

              The federation issuer's URL. Null when the presented credential failed verification.

        - `ip_address: optional string or null`

        - `subject: optional string or null`

          The provider's verified identifier for the caller; its form depends on the provider.

        - `user_agent: optional string or null`

      - `AttestedDeviceActor object`

        An attested mobile device authenticated via Apple App Attest.

        - `type: optional "attested_device_actor"`

          default: attested_device_actor

        - `external_client_id: string`

        - `kid_hash: string`

        - `ip_address: optional string or null`

        - `user_agent: optional string or null`

    - `id: optional string`

      Unique identifier for the activity e.g. 'activity_abcd1234'

    - `compliance_api_enabled: optional boolean or null`

      Whether the compliance API is enabled for the organization after this change.

    - `compliance_api_logging_enabled: optional boolean or null`

      Whether compliance activity logging is enabled for the organization after this change.

    - `created_at: optional string`

      When this activity occurred.

      format: date-time

    - `organization_id: optional string or null`

      Organization ID this activity is associated with

    - `organization_uuid: optional string or null`

      Organization UUID where the activity occurred. Null when the activity is not tied to an organization (for example, login and logout events or calls to the Compliance API).

  - `OrgConnectorDomainGuardUpdated object`

    Enterprise admin changed whether connectors are restricted to verified domains.

    - `type: optional "org_connector_domain_guard_updated"`

      default: org_connector_domain_guard_updated

    - `actor: APIActor or UserActor or UnauthenticatedUserActor or 9 more`

      - `APIActor object`

        - `type: optional "api_actor"`

          default: api_actor

        - `api_key_id: string`

        - `ip_address: string`

        - `user_agent: string`

      - `UserActor object`

        - `type: optional "user_actor"`

          default: user_actor

        - `email_address: string`

          format: email

        - `ip_address: string`

        - `user_agent: string`

        - `user_id: string`

      - `UnauthenticatedUserActor object`

        - `type: optional "unauthenticated_user_actor"`

          default: unauthenticated_user_actor

        - `ip_address: string`

        - `user_agent: string`

        - `unauthenticated_email_address: optional string or null`

          format: email

      - `AnthropicActor object`

        - `type: optional "anthropic_actor"`

          default: anthropic_actor

        - `email_address: optional string or null`

          format: email

      - `SystemActor object`

        Automated background processing performed by Anthropic systems, acting
        without a user or customer credential.

        - `type: optional "system_actor"`

          default: system_actor

        - `service: optional string or null`

          Name of the automated process that performed the action, when known.

      - `AgentActor object`

        An agent acting under its own identity rather than a user's.

        - `type: optional "agent_actor"`

          default: agent_actor

        - `agent_id: string`

          The agent's ID, such as "cagt_01HX...".

      - `AdminAPIKeyActor object`

        - `type: optional "admin_api_key_actor"`

          default: admin_api_key_actor

        - `admin_api_key_id: string`

        - `ip_address: string`

        - `user_agent: string`

      - `ServiceAccountActor object`

        - `type: optional "service_account_actor"`

          default: service_account_actor

        - `ip_address: string`

        - `service_account_id: string`

        - `user_agent: string`

      - `ScimDirectorySyncActor object`

        - `type: optional "scim_directory_sync_actor"`

          default: scim_directory_sync_actor

        - `directory_id: string`

        - `workos_event_id: string`

        - `idp_connection_type: optional string or null`

      - `FederatedIdentityActor object`

        A federated external workload authenticated via a verified OIDC token.

        Carries the verified issuer, subject, and audience claims from the
        presented JWT.

        - `type: optional "federated_identity_actor"`

          default: federated_identity_actor

        - `issuer: string`

        - `subject: string`

        - `audience: optional array of string`

        - `ip_address: optional string or null`

        - `user_agent: optional string or null`

      - `FederatedActor object`

        An external identity asserted by a trusted provider — a cloud-provider
        gateway or a customer-registered federation issuer — acting without an
        Anthropic-provisioned account or service account.

        - `type: optional "federated_actor"`

          default: federated_actor

        - `provider: Aws or Azure or Gcp or Oidc`

          - `Aws object`

            Asserting party: the AWS account the organization is bound to.

            - `type: optional "aws"`

              default: aws

            - `account_id: string`

            - `signed_principal: string`

              The AWS-signed ARN of the IAM principal that requested the token.

          - `Azure object`

            Asserting party: the Azure subscription the organization is bound to.

            - `type: optional "azure"`

              default: azure

            - `subscription_id: string`

          - `Gcp object`

            Asserting party: the GCP project the organization is bound to.

            - `type: optional "gcp"`

              default: gcp

            - `project_number: string`

          - `Oidc object`

            Asserting party: a customer-registered OIDC federation issuer.

            - `type: optional "oidc"`

              default: oidc

            - `issuer: optional string or null`

              The federation issuer's URL. Null when the presented credential failed verification.

        - `ip_address: optional string or null`

        - `subject: optional string or null`

          The provider's verified identifier for the caller; its form depends on the provider.

        - `user_agent: optional string or null`

      - `AttestedDeviceActor object`

        An attested mobile device authenticated via Apple App Attest.

        - `type: optional "attested_device_actor"`

          default: attested_device_actor

        - `external_client_id: string`

        - `kid_hash: string`

        - `ip_address: optional string or null`

        - `user_agent: optional string or null`

    - `enforced: boolean`

    - `id: optional string`

      Unique identifier for the activity e.g. 'activity_abcd1234'

    - `created_at: optional string`

      When this activity occurred.

      format: date-time

    - `organization_id: optional string or null`

      Organization ID this activity is associated with

    - `organization_uuid: optional string or null`

      Organization UUID where the activity occurred. Null when the activity is not tied to an organization (for example, login and logout events or calls to the Compliance API).

  - `OrgCoworkActWithoutAskingModeDisabled object`

    The "Act without asking" mode in Cowork was disabled for the organization, so members can no longer let Claude act without asking for approval.

    - `type: optional "org_cowork_act_without_asking_mode_disabled"`

      default: org_cowork_act_without_asking_mode_disabled

    - `actor: APIActor or UserActor or UnauthenticatedUserActor or 9 more`

      - `APIActor object`

        - `type: optional "api_actor"`

          default: api_actor

        - `api_key_id: string`

        - `ip_address: string`

        - `user_agent: string`

      - `UserActor object`

        - `type: optional "user_actor"`

          default: user_actor

        - `email_address: string`

          format: email

        - `ip_address: string`

        - `user_agent: string`

        - `user_id: string`

      - `UnauthenticatedUserActor object`

        - `type: optional "unauthenticated_user_actor"`

          default: unauthenticated_user_actor

        - `ip_address: string`

        - `user_agent: string`

        - `unauthenticated_email_address: optional string or null`

          format: email

      - `AnthropicActor object`

        - `type: optional "anthropic_actor"`

          default: anthropic_actor

        - `email_address: optional string or null`

          format: email

      - `SystemActor object`

        Automated background processing performed by Anthropic systems, acting
        without a user or customer credential.

        - `type: optional "system_actor"`

          default: system_actor

        - `service: optional string or null`

          Name of the automated process that performed the action, when known.

      - `AgentActor object`

        An agent acting under its own identity rather than a user's.

        - `type: optional "agent_actor"`

          default: agent_actor

        - `agent_id: string`

          The agent's ID, such as "cagt_01HX...".

      - `AdminAPIKeyActor object`

        - `type: optional "admin_api_key_actor"`

          default: admin_api_key_actor

        - `admin_api_key_id: string`

        - `ip_address: string`

        - `user_agent: string`

      - `ServiceAccountActor object`

        - `type: optional "service_account_actor"`

          default: service_account_actor

        - `ip_address: string`

        - `service_account_id: string`

        - `user_agent: string`

      - `ScimDirectorySyncActor object`

        - `type: optional "scim_directory_sync_actor"`

          default: scim_directory_sync_actor

        - `directory_id: string`

        - `workos_event_id: string`

        - `idp_connection_type: optional string or null`

      - `FederatedIdentityActor object`

        A federated external workload authenticated via a verified OIDC token.

        Carries the verified issuer, subject, and audience claims from the
        presented JWT.

        - `type: optional "federated_identity_actor"`

          default: federated_identity_actor

        - `issuer: string`

        - `subject: string`

        - `audience: optional array of string`

        - `ip_address: optional string or null`

        - `user_agent: optional string or null`

      - `FederatedActor object`

        An external identity asserted by a trusted provider — a cloud-provider
        gateway or a customer-registered federation issuer — acting without an
        Anthropic-provisioned account or service account.

        - `type: optional "federated_actor"`

          default: federated_actor

        - `provider: Aws or Azure or Gcp or Oidc`

          - `Aws object`

            Asserting party: the AWS account the organization is bound to.

            - `type: optional "aws"`

              default: aws

            - `account_id: string`

            - `signed_principal: string`

              The AWS-signed ARN of the IAM principal that requested the token.

          - `Azure object`

            Asserting party: the Azure subscription the organization is bound to.

            - `type: optional "azure"`

              default: azure

            - `subscription_id: string`

          - `Gcp object`

            Asserting party: the GCP project the organization is bound to.

            - `type: optional "gcp"`

              default: gcp

            - `project_number: string`

          - `Oidc object`

            Asserting party: a customer-registered OIDC federation issuer.

            - `type: optional "oidc"`

              default: oidc

            - `issuer: optional string or null`

              The federation issuer's URL. Null when the presented credential failed verification.

        - `ip_address: optional string or null`

        - `subject: optional string or null`

          The provider's verified identifier for the caller; its form depends on the provider.

        - `user_agent: optional string or null`

      - `AttestedDeviceActor object`

        An attested mobile device authenticated via Apple App Attest.

        - `type: optional "attested_device_actor"`

          default: attested_device_actor

        - `external_client_id: string`

        - `kid_hash: string`

        - `ip_address: optional string or null`

        - `user_agent: optional string or null`

    - `id: optional string`

      Unique identifier for the activity e.g. 'activity_abcd1234'

    - `created_at: optional string`

      When this activity occurred.

      format: date-time

    - `organization_id: optional string or null`

      Organization ID this activity is associated with

    - `organization_uuid: optional string or null`

      Organization UUID where the activity occurred. Null when the activity is not tied to an organization (for example, login and logout events or calls to the Compliance API).

  - `OrgCoworkActWithoutAskingModeEnabled object`

    The "Act without asking" mode in Cowork was enabled for the organization, allowing members to let Claude act without asking for approval.

    - `type: optional "org_cowork_act_without_asking_mode_enabled"`

      default: org_cowork_act_without_asking_mode_enabled

    - `actor: APIActor or UserActor or UnauthenticatedUserActor or 9 more`

      - `APIActor object`

        - `type: optional "api_actor"`

          default: api_actor

        - `api_key_id: string`

        - `ip_address: string`

        - `user_agent: string`

      - `UserActor object`

        - `type: optional "user_actor"`

          default: user_actor

        - `email_address: string`

          format: email

        - `ip_address: string`

        - `user_agent: string`

        - `user_id: string`

      - `UnauthenticatedUserActor object`

        - `type: optional "unauthenticated_user_actor"`

          default: unauthenticated_user_actor

        - `ip_address: string`

        - `user_agent: string`

        - `unauthenticated_email_address: optional string or null`

          format: email

      - `AnthropicActor object`

        - `type: optional "anthropic_actor"`

          default: anthropic_actor

        - `email_address: optional string or null`

          format: email

      - `SystemActor object`

        Automated background processing performed by Anthropic systems, acting
        without a user or customer credential.

        - `type: optional "system_actor"`

          default: system_actor

        - `service: optional string or null`

          Name of the automated process that performed the action, when known.

      - `AgentActor object`

        An agent acting under its own identity rather than a user's.

        - `type: optional "agent_actor"`

          default: agent_actor

        - `agent_id: string`

          The agent's ID, such as "cagt_01HX...".

      - `AdminAPIKeyActor object`

        - `type: optional "admin_api_key_actor"`

          default: admin_api_key_actor

        - `admin_api_key_id: string`

        - `ip_address: string`

        - `user_agent: string`

      - `ServiceAccountActor object`

        - `type: optional "service_account_actor"`

          default: service_account_actor

        - `ip_address: string`

        - `service_account_id: string`

        - `user_agent: string`

      - `ScimDirectorySyncActor object`

        - `type: optional "scim_directory_sync_actor"`

          default: scim_directory_sync_actor

        - `directory_id: string`

        - `workos_event_id: string`

        - `idp_connection_type: optional string or null`

      - `FederatedIdentityActor object`

        A federated external workload authenticated via a verified OIDC token.

        Carries the verified issuer, subject, and audience claims from the
        presented JWT.

        - `type: optional "federated_identity_actor"`

          default: federated_identity_actor

        - `issuer: string`

        - `subject: string`

        - `audience: optional array of string`

        - `ip_address: optional string or null`

        - `user_agent: optional string or null`

      - `FederatedActor object`

        An external identity asserted by a trusted provider — a cloud-provider
        gateway or a customer-registered federation issuer — acting without an
        Anthropic-provisioned account or service account.

        - `type: optional "federated_actor"`

          default: federated_actor

        - `provider: Aws or Azure or Gcp or Oidc`

          - `Aws object`

            Asserting party: the AWS account the organization is bound to.

            - `type: optional "aws"`

              default: aws

            - `account_id: string`

            - `signed_principal: string`

              The AWS-signed ARN of the IAM principal that requested the token.

          - `Azure object`

            Asserting party: the Azure subscription the organization is bound to.

            - `type: optional "azure"`

              default: azure

            - `subscription_id: string`

          - `Gcp object`

            Asserting party: the GCP project the organization is bound to.

            - `type: optional "gcp"`

              default: gcp

            - `project_number: string`

          - `Oidc object`

            Asserting party: a customer-registered OIDC federation issuer.

            - `type: optional "oidc"`

              default: oidc

            - `issuer: optional string or null`

              The federation issuer's URL. Null when the presented credential failed verification.

        - `ip_address: optional string or null`

        - `subject: optional string or null`

          The provider's verified identifier for the caller; its form depends on the provider.

        - `user_agent: optional string or null`

      - `AttestedDeviceActor object`

        An attested mobile device authenticated via Apple App Attest.

        - `type: optional "attested_device_actor"`

          default: attested_device_actor

        - `external_client_id: string`

        - `kid_hash: string`

        - `ip_address: optional string or null`

        - `user_agent: optional string or null`

    - `id: optional string`

      Unique identifier for the activity e.g. 'activity_abcd1234'

    - `created_at: optional string`

      When this activity occurred.

      format: date-time

    - `organization_id: optional string or null`

      Organization ID this activity is associated with

    - `organization_uuid: optional string or null`

      Organization UUID where the activity occurred. Null when the activity is not tied to an organization (for example, login and logout events or calls to the Compliance API).

  - `OrgCoworkAgentDisabled object`

    Organization Cowork Agent was disabled.

    - `type: optional "org_cowork_agent_disabled"`

      default: org_cowork_agent_disabled

    - `actor: APIActor or UserActor or UnauthenticatedUserActor or 9 more`

      - `APIActor object`

        - `type: optional "api_actor"`

          default: api_actor

        - `api_key_id: string`

        - `ip_address: string`

        - `user_agent: string`

      - `UserActor object`

        - `type: optional "user_actor"`

          default: user_actor

        - `email_address: string`

          format: email

        - `ip_address: string`

        - `user_agent: string`

        - `user_id: string`

      - `UnauthenticatedUserActor object`

        - `type: optional "unauthenticated_user_actor"`

          default: unauthenticated_user_actor

        - `ip_address: string`

        - `user_agent: string`

        - `unauthenticated_email_address: optional string or null`

          format: email

      - `AnthropicActor object`

        - `type: optional "anthropic_actor"`

          default: anthropic_actor

        - `email_address: optional string or null`

          format: email

      - `SystemActor object`

        Automated background processing performed by Anthropic systems, acting
        without a user or customer credential.

        - `type: optional "system_actor"`

          default: system_actor

        - `service: optional string or null`

          Name of the automated process that performed the action, when known.

      - `AgentActor object`

        An agent acting under its own identity rather than a user's.

        - `type: optional "agent_actor"`

          default: agent_actor

        - `agent_id: string`

          The agent's ID, such as "cagt_01HX...".

      - `AdminAPIKeyActor object`

        - `type: optional "admin_api_key_actor"`

          default: admin_api_key_actor

        - `admin_api_key_id: string`

        - `ip_address: string`

        - `user_agent: string`

      - `ServiceAccountActor object`

        - `type: optional "service_account_actor"`

          default: service_account_actor

        - `ip_address: string`

        - `service_account_id: string`

        - `user_agent: string`

      - `ScimDirectorySyncActor object`

        - `type: optional "scim_directory_sync_actor"`

          default: scim_directory_sync_actor

        - `directory_id: string`

        - `workos_event_id: string`

        - `idp_connection_type: optional string or null`

      - `FederatedIdentityActor object`

        A federated external workload authenticated via a verified OIDC token.

        Carries the verified issuer, subject, and audience claims from the
        presented JWT.

        - `type: optional "federated_identity_actor"`

          default: federated_identity_actor

        - `issuer: string`

        - `subject: string`

        - `audience: optional array of string`

        - `ip_address: optional string or null`

        - `user_agent: optional string or null`

      - `FederatedActor object`

        An external identity asserted by a trusted provider — a cloud-provider
        gateway or a customer-registered federation issuer — acting without an
        Anthropic-provisioned account or service account.

        - `type: optional "federated_actor"`

          default: federated_actor

        - `provider: Aws or Azure or Gcp or Oidc`

          - `Aws object`

            Asserting party: the AWS account the organization is bound to.

            - `type: optional "aws"`

              default: aws

            - `account_id: string`

            - `signed_principal: string`

              The AWS-signed ARN of the IAM principal that requested the token.

          - `Azure object`

            Asserting party: the Azure subscription the organization is bound to.

            - `type: optional "azure"`

              default: azure

            - `subscription_id: string`

          - `Gcp object`

            Asserting party: the GCP project the organization is bound to.

            - `type: optional "gcp"`

              default: gcp

            - `project_number: string`

          - `Oidc object`

            Asserting party: a customer-registered OIDC federation issuer.

            - `type: optional "oidc"`

              default: oidc

            - `issuer: optional string or null`

              The federation issuer's URL. Null when the presented credential failed verification.

        - `ip_address: optional string or null`

        - `subject: optional string or null`

          The provider's verified identifier for the caller; its form depends on the provider.

        - `user_agent: optional string or null`

      - `AttestedDeviceActor object`

        An attested mobile device authenticated via Apple App Attest.

        - `type: optional "attested_device_actor"`

          default: attested_device_actor

        - `external_client_id: string`

        - `kid_hash: string`

        - `ip_address: optional string or null`

        - `user_agent: optional string or null`

    - `id: optional string`

      Unique identifier for the activity e.g. 'activity_abcd1234'

    - `created_at: optional string`

      When this activity occurred.

      format: date-time

    - `current_value: optional boolean or null`

      Setting value immediately after this change

    - `organization_id: optional string or null`

      Organization ID this activity is associated with

    - `organization_uuid: optional string or null`

      Organization UUID where the activity occurred. Null when the activity is not tied to an organization (for example, login and logout events or calls to the Compliance API).

    - `previous_value: optional boolean or null`

      Setting value immediately before this change

  - `OrgCoworkAgentEnabled object`

    Organization Cowork Agent was enabled.

    - `type: optional "org_cowork_agent_enabled"`

      default: org_cowork_agent_enabled

    - `actor: APIActor or UserActor or UnauthenticatedUserActor or 9 more`

      - `APIActor object`

        - `type: optional "api_actor"`

          default: api_actor

        - `api_key_id: string`

        - `ip_address: string`

        - `user_agent: string`

      - `UserActor object`

        - `type: optional "user_actor"`

          default: user_actor

        - `email_address: string`

          format: email

        - `ip_address: string`

        - `user_agent: string`

        - `user_id: string`

      - `UnauthenticatedUserActor object`

        - `type: optional "unauthenticated_user_actor"`

          default: unauthenticated_user_actor

        - `ip_address: string`

        - `user_agent: string`

        - `unauthenticated_email_address: optional string or null`

          format: email

      - `AnthropicActor object`

        - `type: optional "anthropic_actor"`

          default: anthropic_actor

        - `email_address: optional string or null`

          format: email

      - `SystemActor object`

        Automated background processing performed by Anthropic systems, acting
        without a user or customer credential.

        - `type: optional "system_actor"`

          default: system_actor

        - `service: optional string or null`

          Name of the automated process that performed the action, when known.

      - `AgentActor object`

        An agent acting under its own identity rather than a user's.

        - `type: optional "agent_actor"`

          default: agent_actor

        - `agent_id: string`

          The agent's ID, such as "cagt_01HX...".

      - `AdminAPIKeyActor object`

        - `type: optional "admin_api_key_actor"`

          default: admin_api_key_actor

        - `admin_api_key_id: string`

        - `ip_address: string`

        - `user_agent: string`

      - `ServiceAccountActor object`

        - `type: optional "service_account_actor"`

          default: service_account_actor

        - `ip_address: string`

        - `service_account_id: string`

        - `user_agent: string`

      - `ScimDirectorySyncActor object`

        - `type: optional "scim_directory_sync_actor"`

          default: scim_directory_sync_actor

        - `directory_id: string`

        - `workos_event_id: string`

        - `idp_connection_type: optional string or null`

      - `FederatedIdentityActor object`

        A federated external workload authenticated via a verified OIDC token.

        Carries the verified issuer, subject, and audience claims from the
        presented JWT.

        - `type: optional "federated_identity_actor"`

          default: federated_identity_actor

        - `issuer: string`

        - `subject: string`

        - `audience: optional array of string`

        - `ip_address: optional string or null`

        - `user_agent: optional string or null`

      - `FederatedActor object`

        An external identity asserted by a trusted provider — a cloud-provider
        gateway or a customer-registered federation issuer — acting without an
        Anthropic-provisioned account or service account.

        - `type: optional "federated_actor"`

          default: federated_actor

        - `provider: Aws or Azure or Gcp or Oidc`

          - `Aws object`

            Asserting party: the AWS account the organization is bound to.

            - `type: optional "aws"`

              default: aws

            - `account_id: string`

            - `signed_principal: string`

              The AWS-signed ARN of the IAM principal that requested the token.

          - `Azure object`

            Asserting party: the Azure subscription the organization is bound to.

            - `type: optional "azure"`

              default: azure

            - `subscription_id: string`

          - `Gcp object`

            Asserting party: the GCP project the organization is bound to.

            - `type: optional "gcp"`

              default: gcp

            - `project_number: string`

          - `Oidc object`

            Asserting party: a customer-registered OIDC federation issuer.

            - `type: optional "oidc"`

              default: oidc

            - `issuer: optional string or null`

              The federation issuer's URL. Null when the presented credential failed verification.

        - `ip_address: optional string or null`

        - `subject: optional string or null`

          The provider's verified identifier for the caller; its form depends on the provider.

        - `user_agent: optional string or null`

      - `AttestedDeviceActor object`

        An attested mobile device authenticated via Apple App Attest.

        - `type: optional "attested_device_actor"`

          default: attested_device_actor

        - `external_client_id: string`

        - `kid_hash: string`

        - `ip_address: optional string or null`

        - `user_agent: optional string or null`

    - `id: optional string`

      Unique identifier for the activity e.g. 'activity_abcd1234'

    - `created_at: optional string`

      When this activity occurred.

      format: date-time

    - `current_value: optional boolean or null`

      Setting value immediately after this change

    - `organization_id: optional string or null`

      Organization ID this activity is associated with

    - `organization_uuid: optional string or null`

      Organization UUID where the activity occurred. Null when the activity is not tied to an organization (for example, login and logout events or calls to the Compliance API).

    - `previous_value: optional boolean or null`

      Setting value immediately before this change

  - `OrgCoworkAutoModeDisabled object`

    The "Auto" permission mode in Cowork was disabled for the organization, so members can no longer let Claude approve its own actions after a safety check.

    - `type: optional "org_cowork_auto_mode_disabled"`

      default: org_cowork_auto_mode_disabled

    - `actor: APIActor or UserActor or UnauthenticatedUserActor or 9 more`

      - `APIActor object`

        - `type: optional "api_actor"`

          default: api_actor

        - `api_key_id: string`

        - `ip_address: string`

        - `user_agent: string`

      - `UserActor object`

        - `type: optional "user_actor"`

          default: user_actor

        - `email_address: string`

          format: email

        - `ip_address: string`

        - `user_agent: string`

        - `user_id: string`

      - `UnauthenticatedUserActor object`

        - `type: optional "unauthenticated_user_actor"`

          default: unauthenticated_user_actor

        - `ip_address: string`

        - `user_agent: string`

        - `unauthenticated_email_address: optional string or null`

          format: email

      - `AnthropicActor object`

        - `type: optional "anthropic_actor"`

          default: anthropic_actor

        - `email_address: optional string or null`

          format: email

      - `SystemActor object`

        Automated background processing performed by Anthropic systems, acting
        without a user or customer credential.

        - `type: optional "system_actor"`

          default: system_actor

        - `service: optional string or null`

          Name of the automated process that performed the action, when known.

      - `AgentActor object`

        An agent acting under its own identity rather than a user's.

        - `type: optional "agent_actor"`

          default: agent_actor

        - `agent_id: string`

          The agent's ID, such as "cagt_01HX...".

      - `AdminAPIKeyActor object`

        - `type: optional "admin_api_key_actor"`

          default: admin_api_key_actor

        - `admin_api_key_id: string`

        - `ip_address: string`

        - `user_agent: string`

      - `ServiceAccountActor object`

        - `type: optional "service_account_actor"`

          default: service_account_actor

        - `ip_address: string`

        - `service_account_id: string`

        - `user_agent: string`

      - `ScimDirectorySyncActor object`

        - `type: optional "scim_directory_sync_actor"`

          default: scim_directory_sync_actor

        - `directory_id: string`

        - `workos_event_id: string`

        - `idp_connection_type: optional string or null`

      - `FederatedIdentityActor object`

        A federated external workload authenticated via a verified OIDC token.

        Carries the verified issuer, subject, and audience claims from the
        presented JWT.

        - `type: optional "federated_identity_actor"`

          default: federated_identity_actor

        - `issuer: string`

        - `subject: string`

        - `audience: optional array of string`

        - `ip_address: optional string or null`

        - `user_agent: optional string or null`

      - `FederatedActor object`

        An external identity asserted by a trusted provider — a cloud-provider
        gateway or a customer-registered federation issuer — acting without an
        Anthropic-provisioned account or service account.

        - `type: optional "federated_actor"`

          default: federated_actor

        - `provider: Aws or Azure or Gcp or Oidc`

          - `Aws object`

            Asserting party: the AWS account the organization is bound to.

            - `type: optional "aws"`

              default: aws

            - `account_id: string`

            - `signed_principal: string`

              The AWS-signed ARN of the IAM principal that requested the token.

          - `Azure object`

            Asserting party: the Azure subscription the organization is bound to.

            - `type: optional "azure"`

              default: azure

            - `subscription_id: string`

          - `Gcp object`

            Asserting party: the GCP project the organization is bound to.

            - `type: optional "gcp"`

              default: gcp

            - `project_number: string`

          - `Oidc object`

            Asserting party: a customer-registered OIDC federation issuer.

            - `type: optional "oidc"`

              default: oidc

            - `issuer: optional string or null`

              The federation issuer's URL. Null when the presented credential failed verification.

        - `ip_address: optional string or null`

        - `subject: optional string or null`

          The provider's verified identifier for the caller; its form depends on the provider.

        - `user_agent: optional string or null`

      - `AttestedDeviceActor object`

        An attested mobile device authenticated via Apple App Attest.

        - `type: optional "attested_device_actor"`

          default: attested_device_actor

        - `external_client_id: string`

        - `kid_hash: string`

        - `ip_address: optional string or null`

        - `user_agent: optional string or null`

    - `id: optional string`

      Unique identifier for the activity e.g. 'activity_abcd1234'

    - `created_at: optional string`

      When this activity occurred.

      format: date-time

    - `organization_id: optional string or null`

      Organization ID this activity is associated with

    - `organization_uuid: optional string or null`

      Organization UUID where the activity occurred. Null when the activity is not tied to an organization (for example, login and logout events or calls to the Compliance API).

  - `OrgCoworkAutoModeEnabled object`

    The "Auto" permission mode in Cowork was enabled for the organization, allowing members to let Claude approve its own actions after a safety check.

    - `type: optional "org_cowork_auto_mode_enabled"`

      default: org_cowork_auto_mode_enabled

    - `actor: APIActor or UserActor or UnauthenticatedUserActor or 9 more`

      - `APIActor object`

        - `type: optional "api_actor"`

          default: api_actor

        - `api_key_id: string`

        - `ip_address: string`

        - `user_agent: string`

      - `UserActor object`

        - `type: optional "user_actor"`

          default: user_actor

        - `email_address: string`

          format: email

        - `ip_address: string`

        - `user_agent: string`

        - `user_id: string`

      - `UnauthenticatedUserActor object`

        - `type: optional "unauthenticated_user_actor"`

          default: unauthenticated_user_actor

        - `ip_address: string`

        - `user_agent: string`

        - `unauthenticated_email_address: optional string or null`

          format: email

      - `AnthropicActor object`

        - `type: optional "anthropic_actor"`

          default: anthropic_actor

        - `email_address: optional string or null`

          format: email

      - `SystemActor object`

        Automated background processing performed by Anthropic systems, acting
        without a user or customer credential.

        - `type: optional "system_actor"`

          default: system_actor

        - `service: optional string or null`

          Name of the automated process that performed the action, when known.

      - `AgentActor object`

        An agent acting under its own identity rather than a user's.

        - `type: optional "agent_actor"`

          default: agent_actor

        - `agent_id: string`

          The agent's ID, such as "cagt_01HX...".

      - `AdminAPIKeyActor object`

        - `type: optional "admin_api_key_actor"`

          default: admin_api_key_actor

        - `admin_api_key_id: string`

        - `ip_address: string`

        - `user_agent: string`

      - `ServiceAccountActor object`

        - `type: optional "service_account_actor"`

          default: service_account_actor

        - `ip_address: string`

        - `service_account_id: string`

        - `user_agent: string`

      - `ScimDirectorySyncActor object`

        - `type: optional "scim_directory_sync_actor"`

          default: scim_directory_sync_actor

        - `directory_id: string`

        - `workos_event_id: string`

        - `idp_connection_type: optional string or null`

      - `FederatedIdentityActor object`

        A federated external workload authenticated via a verified OIDC token.

        Carries the verified issuer, subject, and audience claims from the
        presented JWT.

        - `type: optional "federated_identity_actor"`

          default: federated_identity_actor

        - `issuer: string`

        - `subject: string`

        - `audience: optional array of string`

        - `ip_address: optional string or null`

        - `user_agent: optional string or null`

      - `FederatedActor object`

        An external identity asserted by a trusted provider — a cloud-provider
        gateway or a customer-registered federation issuer — acting without an
        Anthropic-provisioned account or service account.

        - `type: optional "federated_actor"`

          default: federated_actor

        - `provider: Aws or Azure or Gcp or Oidc`

          - `Aws object`

            Asserting party: the AWS account the organization is bound to.

            - `type: optional "aws"`

              default: aws

            - `account_id: string`

            - `signed_principal: string`

              The AWS-signed ARN of the IAM principal that requested the token.

          - `Azure object`

            Asserting party: the Azure subscription the organization is bound to.

            - `type: optional "azure"`

              default: azure

            - `subscription_id: string`

          - `Gcp object`

            Asserting party: the GCP project the organization is bound to.

            - `type: optional "gcp"`

              default: gcp

            - `project_number: string`

          - `Oidc object`

            Asserting party: a customer-registered OIDC federation issuer.

            - `type: optional "oidc"`

              default: oidc

            - `issuer: optional string or null`

              The federation issuer's URL. Null when the presented credential failed verification.

        - `ip_address: optional string or null`

        - `subject: optional string or null`

          The provider's verified identifier for the caller; its form depends on the provider.

        - `user_agent: optional string or null`

      - `AttestedDeviceActor object`

        An attested mobile device authenticated via Apple App Attest.

        - `type: optional "attested_device_actor"`

          default: attested_device_actor

        - `external_client_id: string`

        - `kid_hash: string`

        - `ip_address: optional string or null`

        - `user_agent: optional string or null`

    - `id: optional string`

      Unique identifier for the activity e.g. 'activity_abcd1234'

    - `created_at: optional string`

      When this activity occurred.

      format: date-time

    - `organization_id: optional string or null`

      Organization ID this activity is associated with

    - `organization_uuid: optional string or null`

      Organization UUID where the activity occurred. Null when the activity is not tied to an organization (for example, login and logout events or calls to the Compliance API).

  - `OrgCoworkBrowserPaneDisabled object`

    The in-app browser in Cowork was disabled for the organization, so Claude can no longer open or use websites in a browser pane during members' Cowork sessions.

    - `type: optional "org_cowork_browser_pane_disabled"`

      default: org_cowork_browser_pane_disabled

    - `actor: APIActor or UserActor or UnauthenticatedUserActor or 9 more`

      - `APIActor object`

        - `type: optional "api_actor"`

          default: api_actor

        - `api_key_id: string`

        - `ip_address: string`

        - `user_agent: string`

      - `UserActor object`

        - `type: optional "user_actor"`

          default: user_actor

        - `email_address: string`

          format: email

        - `ip_address: string`

        - `user_agent: string`

        - `user_id: string`

      - `UnauthenticatedUserActor object`

        - `type: optional "unauthenticated_user_actor"`

          default: unauthenticated_user_actor

        - `ip_address: string`

        - `user_agent: string`

        - `unauthenticated_email_address: optional string or null`

          format: email

      - `AnthropicActor object`

        - `type: optional "anthropic_actor"`

          default: anthropic_actor

        - `email_address: optional string or null`

          format: email

      - `SystemActor object`

        Automated background processing performed by Anthropic systems, acting
        without a user or customer credential.

        - `type: optional "system_actor"`

          default: system_actor

        - `service: optional string or null`

          Name of the automated process that performed the action, when known.

      - `AgentActor object`

        An agent acting under its own identity rather than a user's.

        - `type: optional "agent_actor"`

          default: agent_actor

        - `agent_id: string`

          The agent's ID, such as "cagt_01HX...".

      - `AdminAPIKeyActor object`

        - `type: optional "admin_api_key_actor"`

          default: admin_api_key_actor

        - `admin_api_key_id: string`

        - `ip_address: string`

        - `user_agent: string`

      - `ServiceAccountActor object`

        - `type: optional "service_account_actor"`

          default: service_account_actor

        - `ip_address: string`

        - `service_account_id: string`

        - `user_agent: string`

      - `ScimDirectorySyncActor object`

        - `type: optional "scim_directory_sync_actor"`

          default: scim_directory_sync_actor

        - `directory_id: string`

        - `workos_event_id: string`

        - `idp_connection_type: optional string or null`

      - `FederatedIdentityActor object`

        A federated external workload authenticated via a verified OIDC token.

        Carries the verified issuer, subject, and audience claims from the
        presented JWT.

        - `type: optional "federated_identity_actor"`

          default: federated_identity_actor

        - `issuer: string`

        - `subject: string`

        - `audience: optional array of string`

        - `ip_address: optional string or null`

        - `user_agent: optional string or null`

      - `FederatedActor object`

        An external identity asserted by a trusted provider — a cloud-provider
        gateway or a customer-registered federation issuer — acting without an
        Anthropic-provisioned account or service account.

        - `type: optional "federated_actor"`

          default: federated_actor

        - `provider: Aws or Azure or Gcp or Oidc`

          - `Aws object`

            Asserting party: the AWS account the organization is bound to.

            - `type: optional "aws"`

              default: aws

            - `account_id: string`

            - `signed_principal: string`

              The AWS-signed ARN of the IAM principal that requested the token.

          - `Azure object`

            Asserting party: the Azure subscription the organization is bound to.

            - `type: optional "azure"`

              default: azure

            - `subscription_id: string`

          - `Gcp object`

            Asserting party: the GCP project the organization is bound to.

            - `type: optional "gcp"`

              default: gcp

            - `project_number: string`

          - `Oidc object`

            Asserting party: a customer-registered OIDC federation issuer.

            - `type: optional "oidc"`

              default: oidc

            - `issuer: optional string or null`

              The federation issuer's URL. Null when the presented credential failed verification.

        - `ip_address: optional string or null`

        - `subject: optional string or null`

          The provider's verified identifier for the caller; its form depends on the provider.

        - `user_agent: optional string or null`

      - `AttestedDeviceActor object`

        An attested mobile device authenticated via Apple App Attest.

        - `type: optional "attested_device_actor"`

          default: attested_device_actor

        - `external_client_id: string`

        - `kid_hash: string`

        - `ip_address: optional string or null`

        - `user_agent: optional string or null`

    - `id: optional string`

      Unique identifier for the activity e.g. 'activity_abcd1234'

    - `created_at: optional string`

      When this activity occurred.

      format: date-time

    - `organization_id: optional string or null`

      Organization ID this activity is associated with

    - `organization_uuid: optional string or null`

      Organization UUID where the activity occurred. Null when the activity is not tied to an organization (for example, login and logout events or calls to the Compliance API).

  - `OrgCoworkBrowserPaneEnabled object`

    The in-app browser in Cowork was enabled for the organization, letting Claude open and use websites in a browser pane during members' Cowork sessions.

    - `type: optional "org_cowork_browser_pane_enabled"`

      default: org_cowork_browser_pane_enabled

    - `actor: APIActor or UserActor or UnauthenticatedUserActor or 9 more`

      - `APIActor object`

        - `type: optional "api_actor"`

          default: api_actor

        - `api_key_id: string`

        - `ip_address: string`

        - `user_agent: string`

      - `UserActor object`

        - `type: optional "user_actor"`

          default: user_actor

        - `email_address: string`

          format: email

        - `ip_address: string`

        - `user_agent: string`

        - `user_id: string`

      - `UnauthenticatedUserActor object`

        - `type: optional "unauthenticated_user_actor"`

          default: unauthenticated_user_actor

        - `ip_address: string`

        - `user_agent: string`

        - `unauthenticated_email_address: optional string or null`

          format: email

      - `AnthropicActor object`

        - `type: optional "anthropic_actor"`

          default: anthropic_actor

        - `email_address: optional string or null`

          format: email

      - `SystemActor object`

        Automated background processing performed by Anthropic systems, acting
        without a user or customer credential.

        - `type: optional "system_actor"`

          default: system_actor

        - `service: optional string or null`

          Name of the automated process that performed the action, when known.

      - `AgentActor object`

        An agent acting under its own identity rather than a user's.

        - `type: optional "agent_actor"`

          default: agent_actor

        - `agent_id: string`

          The agent's ID, such as "cagt_01HX...".

      - `AdminAPIKeyActor object`

        - `type: optional "admin_api_key_actor"`

          default: admin_api_key_actor

        - `admin_api_key_id: string`

        - `ip_address: string`

        - `user_agent: string`

      - `ServiceAccountActor object`

        - `type: optional "service_account_actor"`

          default: service_account_actor

        - `ip_address: string`

        - `service_account_id: string`

        - `user_agent: string`

      - `ScimDirectorySyncActor object`

        - `type: optional "scim_directory_sync_actor"`

          default: scim_directory_sync_actor

        - `directory_id: string`

        - `workos_event_id: string`

        - `idp_connection_type: optional string or null`

      - `FederatedIdentityActor object`

        A federated external workload authenticated via a verified OIDC token.

        Carries the verified issuer, subject, and audience claims from the
        presented JWT.

        - `type: optional "federated_identity_actor"`

          default: federated_identity_actor

        - `issuer: string`

        - `subject: string`

        - `audience: optional array of string`

        - `ip_address: optional string or null`

        - `user_agent: optional string or null`

      - `FederatedActor object`

        An external identity asserted by a trusted provider — a cloud-provider
        gateway or a customer-registered federation issuer — acting without an
        Anthropic-provisioned account or service account.

        - `type: optional "federated_actor"`

          default: federated_actor

        - `provider: Aws or Azure or Gcp or Oidc`

          - `Aws object`

            Asserting party: the AWS account the organization is bound to.

            - `type: optional "aws"`

              default: aws

            - `account_id: string`

            - `signed_principal: string`

              The AWS-signed ARN of the IAM principal that requested the token.

          - `Azure object`

            Asserting party: the Azure subscription the organization is bound to.

            - `type: optional "azure"`

              default: azure

            - `subscription_id: string`

          - `Gcp object`

            Asserting party: the GCP project the organization is bound to.

            - `type: optional "gcp"`

              default: gcp

            - `project_number: string`

          - `Oidc object`

            Asserting party: a customer-registered OIDC federation issuer.

            - `type: optional "oidc"`

              default: oidc

            - `issuer: optional string or null`

              The federation issuer's URL. Null when the presented credential failed verification.

        - `ip_address: optional string or null`

        - `subject: optional string or null`

          The provider's verified identifier for the caller; its form depends on the provider.

        - `user_agent: optional string or null`

      - `AttestedDeviceActor object`

        An attested mobile device authenticated via Apple App Attest.

        - `type: optional "attested_device_actor"`

          default: attested_device_actor

        - `external_client_id: string`

        - `kid_hash: string`

        - `ip_address: optional string or null`

        - `user_agent: optional string or null`

    - `id: optional string`

      Unique identifier for the activity e.g. 'activity_abcd1234'

    - `created_at: optional string`

      When this activity occurred.

      format: date-time

    - `organization_id: optional string or null`

      Organization ID this activity is associated with

    - `organization_uuid: optional string or null`

      Organization UUID where the activity occurred. Null when the activity is not tied to an organization (for example, login and logout events or calls to the Compliance API).

  - `OrgCoworkDisabled object`

    Organization cowork was disabled.

    - `type: optional "org_cowork_disabled"`

      default: org_cowork_disabled

    - `actor: APIActor or UserActor or UnauthenticatedUserActor or 9 more`

      - `APIActor object`

        - `type: optional "api_actor"`

          default: api_actor

        - `api_key_id: string`

        - `ip_address: string`

        - `user_agent: string`

      - `UserActor object`

        - `type: optional "user_actor"`

          default: user_actor

        - `email_address: string`

          format: email

        - `ip_address: string`

        - `user_agent: string`

        - `user_id: string`

      - `UnauthenticatedUserActor object`

        - `type: optional "unauthenticated_user_actor"`

          default: unauthenticated_user_actor

        - `ip_address: string`

        - `user_agent: string`

        - `unauthenticated_email_address: optional string or null`

          format: email

      - `AnthropicActor object`

        - `type: optional "anthropic_actor"`

          default: anthropic_actor

        - `email_address: optional string or null`

          format: email

      - `SystemActor object`

        Automated background processing performed by Anthropic systems, acting
        without a user or customer credential.

        - `type: optional "system_actor"`

          default: system_actor

        - `service: optional string or null`

          Name of the automated process that performed the action, when known.

      - `AgentActor object`

        An agent acting under its own identity rather than a user's.

        - `type: optional "agent_actor"`

          default: agent_actor

        - `agent_id: string`

          The agent's ID, such as "cagt_01HX...".

      - `AdminAPIKeyActor object`

        - `type: optional "admin_api_key_actor"`

          default: admin_api_key_actor

        - `admin_api_key_id: string`

        - `ip_address: string`

        - `user_agent: string`

      - `ServiceAccountActor object`

        - `type: optional "service_account_actor"`

          default: service_account_actor

        - `ip_address: string`

        - `service_account_id: string`

        - `user_agent: string`

      - `ScimDirectorySyncActor object`

        - `type: optional "scim_directory_sync_actor"`

          default: scim_directory_sync_actor

        - `directory_id: string`

        - `workos_event_id: string`

        - `idp_connection_type: optional string or null`

      - `FederatedIdentityActor object`

        A federated external workload authenticated via a verified OIDC token.

        Carries the verified issuer, subject, and audience claims from the
        presented JWT.

        - `type: optional "federated_identity_actor"`

          default: federated_identity_actor

        - `issuer: string`

        - `subject: string`

        - `audience: optional array of string`

        - `ip_address: optional string or null`

        - `user_agent: optional string or null`

      - `FederatedActor object`

        An external identity asserted by a trusted provider — a cloud-provider
        gateway or a customer-registered federation issuer — acting without an
        Anthropic-provisioned account or service account.

        - `type: optional "federated_actor"`

          default: federated_actor

        - `provider: Aws or Azure or Gcp or Oidc`

          - `Aws object`

            Asserting party: the AWS account the organization is bound to.

            - `type: optional "aws"`

              default: aws

            - `account_id: string`

            - `signed_principal: string`

              The AWS-signed ARN of the IAM principal that requested the token.

          - `Azure object`

            Asserting party: the Azure subscription the organization is bound to.

            - `type: optional "azure"`

              default: azure

            - `subscription_id: string`

          - `Gcp object`

            Asserting party: the GCP project the organization is bound to.

            - `type: optional "gcp"`

              default: gcp

            - `project_number: string`

          - `Oidc object`

            Asserting party: a customer-registered OIDC federation issuer.

            - `type: optional "oidc"`

              default: oidc

            - `issuer: optional string or null`

              The federation issuer's URL. Null when the presented credential failed verification.

        - `ip_address: optional string or null`

        - `subject: optional string or null`

          The provider's verified identifier for the caller; its form depends on the provider.

        - `user_agent: optional string or null`

      - `AttestedDeviceActor object`

        An attested mobile device authenticated via Apple App Attest.

        - `type: optional "attested_device_actor"`

          default: attested_device_actor

        - `external_client_id: string`

        - `kid_hash: string`

        - `ip_address: optional string or null`

        - `user_agent: optional string or null`

    - `id: optional string`

      Unique identifier for the activity e.g. 'activity_abcd1234'

    - `created_at: optional string`

      When this activity occurred.

      format: date-time

    - `current_value: optional boolean or null`

      Setting value immediately after this change

    - `organization_id: optional string or null`

      Organization ID this activity is associated with

    - `organization_uuid: optional string or null`

      Organization UUID where the activity occurred. Null when the activity is not tied to an organization (for example, login and logout events or calls to the Compliance API).

    - `previous_value: optional boolean or null`

      Setting value immediately before this change

  - `OrgCoworkEnabled object`

    Organization cowork was enabled.

    - `type: optional "org_cowork_enabled"`

      default: org_cowork_enabled

    - `actor: APIActor or UserActor or UnauthenticatedUserActor or 9 more`

      - `APIActor object`

        - `type: optional "api_actor"`

          default: api_actor

        - `api_key_id: string`

        - `ip_address: string`

        - `user_agent: string`

      - `UserActor object`

        - `type: optional "user_actor"`

          default: user_actor

        - `email_address: string`

          format: email

        - `ip_address: string`

        - `user_agent: string`

        - `user_id: string`

      - `UnauthenticatedUserActor object`

        - `type: optional "unauthenticated_user_actor"`

          default: unauthenticated_user_actor

        - `ip_address: string`

        - `user_agent: string`

        - `unauthenticated_email_address: optional string or null`

          format: email

      - `AnthropicActor object`

        - `type: optional "anthropic_actor"`

          default: anthropic_actor

        - `email_address: optional string or null`

          format: email

      - `SystemActor object`

        Automated background processing performed by Anthropic systems, acting
        without a user or customer credential.

        - `type: optional "system_actor"`

          default: system_actor

        - `service: optional string or null`

          Name of the automated process that performed the action, when known.

      - `AgentActor object`

        An agent acting under its own identity rather than a user's.

        - `type: optional "agent_actor"`

          default: agent_actor

        - `agent_id: string`

          The agent's ID, such as "cagt_01HX...".

      - `AdminAPIKeyActor object`

        - `type: optional "admin_api_key_actor"`

          default: admin_api_key_actor

        - `admin_api_key_id: string`

        - `ip_address: string`

        - `user_agent: string`

      - `ServiceAccountActor object`

        - `type: optional "service_account_actor"`

          default: service_account_actor

        - `ip_address: string`

        - `service_account_id: string`

        - `user_agent: string`

      - `ScimDirectorySyncActor object`

        - `type: optional "scim_directory_sync_actor"`

          default: scim_directory_sync_actor

        - `directory_id: string`

        - `workos_event_id: string`

        - `idp_connection_type: optional string or null`

      - `FederatedIdentityActor object`

        A federated external workload authenticated via a verified OIDC token.

        Carries the verified issuer, subject, and audience claims from the
        presented JWT.

        - `type: optional "federated_identity_actor"`

          default: federated_identity_actor

        - `issuer: string`

        - `subject: string`

        - `audience: optional array of string`

        - `ip_address: optional string or null`

        - `user_agent: optional string or null`

      - `FederatedActor object`

        An external identity asserted by a trusted provider — a cloud-provider
        gateway or a customer-registered federation issuer — acting without an
        Anthropic-provisioned account or service account.

        - `type: optional "federated_actor"`

          default: federated_actor

        - `provider: Aws or Azure or Gcp or Oidc`

          - `Aws object`

            Asserting party: the AWS account the organization is bound to.

            - `type: optional "aws"`

              default: aws

            - `account_id: string`

            - `signed_principal: string`

              The AWS-signed ARN of the IAM principal that requested the token.

          - `Azure object`

            Asserting party: the Azure subscription the organization is bound to.

            - `type: optional "azure"`

              default: azure

            - `subscription_id: string`

          - `Gcp object`

            Asserting party: the GCP project the organization is bound to.

            - `type: optional "gcp"`

              default: gcp

            - `project_number: string`

          - `Oidc object`

            Asserting party: a customer-registered OIDC federation issuer.

            - `type: optional "oidc"`

              default: oidc

            - `issuer: optional string or null`

              The federation issuer's URL. Null when the presented credential failed verification.

        - `ip_address: optional string or null`

        - `subject: optional string or null`

          The provider's verified identifier for the caller; its form depends on the provider.

        - `user_agent: optional string or null`

      - `AttestedDeviceActor object`

        An attested mobile device authenticated via Apple App Attest.

        - `type: optional "attested_device_actor"`

          default: attested_device_actor

        - `external_client_id: string`

        - `kid_hash: string`

        - `ip_address: optional string or null`

        - `user_agent: optional string or null`

    - `id: optional string`

      Unique identifier for the activity e.g. 'activity_abcd1234'

    - `created_at: optional string`

      When this activity occurred.

      format: date-time

    - `current_value: optional boolean or null`

      Setting value immediately after this change

    - `organization_id: optional string or null`

      Organization ID this activity is associated with

    - `organization_uuid: optional string or null`

      Organization UUID where the activity occurred. Null when the activity is not tied to an organization (for example, login and logout events or calls to the Compliance API).

    - `previous_value: optional boolean or null`

      Setting value immediately before this change

  - `OrgCoworkMcpAlwaysAllowDisabled object`

    The "Always allow" option for connector tools in Cowork was disabled for the organization, so each use of a connector tool that can make changes requires approval. Read-only connector tools are not affected by this setting.

    - `type: optional "org_cowork_mcp_always_allow_disabled"`

      default: org_cowork_mcp_always_allow_disabled

    - `actor: APIActor or UserActor or UnauthenticatedUserActor or 9 more`

      - `APIActor object`

        - `type: optional "api_actor"`

          default: api_actor

        - `api_key_id: string`

        - `ip_address: string`

        - `user_agent: string`

      - `UserActor object`

        - `type: optional "user_actor"`

          default: user_actor

        - `email_address: string`

          format: email

        - `ip_address: string`

        - `user_agent: string`

        - `user_id: string`

      - `UnauthenticatedUserActor object`

        - `type: optional "unauthenticated_user_actor"`

          default: unauthenticated_user_actor

        - `ip_address: string`

        - `user_agent: string`

        - `unauthenticated_email_address: optional string or null`

          format: email

      - `AnthropicActor object`

        - `type: optional "anthropic_actor"`

          default: anthropic_actor

        - `email_address: optional string or null`

          format: email

      - `SystemActor object`

        Automated background processing performed by Anthropic systems, acting
        without a user or customer credential.

        - `type: optional "system_actor"`

          default: system_actor

        - `service: optional string or null`

          Name of the automated process that performed the action, when known.

      - `AgentActor object`

        An agent acting under its own identity rather than a user's.

        - `type: optional "agent_actor"`

          default: agent_actor

        - `agent_id: string`

          The agent's ID, such as "cagt_01HX...".

      - `AdminAPIKeyActor object`

        - `type: optional "admin_api_key_actor"`

          default: admin_api_key_actor

        - `admin_api_key_id: string`

        - `ip_address: string`

        - `user_agent: string`

      - `ServiceAccountActor object`

        - `type: optional "service_account_actor"`

          default: service_account_actor

        - `ip_address: string`

        - `service_account_id: string`

        - `user_agent: string`

      - `ScimDirectorySyncActor object`

        - `type: optional "scim_directory_sync_actor"`

          default: scim_directory_sync_actor

        - `directory_id: string`

        - `workos_event_id: string`

        - `idp_connection_type: optional string or null`

      - `FederatedIdentityActor object`

        A federated external workload authenticated via a verified OIDC token.

        Carries the verified issuer, subject, and audience claims from the
        presented JWT.

        - `type: optional "federated_identity_actor"`

          default: federated_identity_actor

        - `issuer: string`

        - `subject: string`

        - `audience: optional array of string`

        - `ip_address: optional string or null`

        - `user_agent: optional string or null`

      - `FederatedActor object`

        An external identity asserted by a trusted provider — a cloud-provider
        gateway or a customer-registered federation issuer — acting without an
        Anthropic-provisioned account or service account.

        - `type: optional "federated_actor"`

          default: federated_actor

        - `provider: Aws or Azure or Gcp or Oidc`

          - `Aws object`

            Asserting party: the AWS account the organization is bound to.

            - `type: optional "aws"`

              default: aws

            - `account_id: string`

            - `signed_principal: string`

              The AWS-signed ARN of the IAM principal that requested the token.

          - `Azure object`

            Asserting party: the Azure subscription the organization is bound to.

            - `type: optional "azure"`

              default: azure

            - `subscription_id: string`

          - `Gcp object`

            Asserting party: the GCP project the organization is bound to.

            - `type: optional "gcp"`

              default: gcp

            - `project_number: string`

          - `Oidc object`

            Asserting party: a customer-registered OIDC federation issuer.

            - `type: optional "oidc"`

              default: oidc

            - `issuer: optional string or null`

              The federation issuer's URL. Null when the presented credential failed verification.

        - `ip_address: optional string or null`

        - `subject: optional string or null`

          The provider's verified identifier for the caller; its form depends on the provider.

        - `user_agent: optional string or null`

      - `AttestedDeviceActor object`

        An attested mobile device authenticated via Apple App Attest.

        - `type: optional "attested_device_actor"`

          default: attested_device_actor

        - `external_client_id: string`

        - `kid_hash: string`

        - `ip_address: optional string or null`

        - `user_agent: optional string or null`

    - `id: optional string`

      Unique identifier for the activity e.g. 'activity_abcd1234'

    - `created_at: optional string`

      When this activity occurred.

      format: date-time

    - `organization_id: optional string or null`

      Organization ID this activity is associated with

    - `organization_uuid: optional string or null`

      Organization UUID where the activity occurred. Null when the activity is not tied to an organization (for example, login and logout events or calls to the Compliance API).

  - `OrgCoworkMcpAlwaysAllowEnabled object`

    The "Always allow" option for connector tools in Cowork was enabled for the organization, letting members approve a connector tool that can make changes once and allow its later uses automatically. Read-only connector tools are not affected by this setting.

    - `type: optional "org_cowork_mcp_always_allow_enabled"`

      default: org_cowork_mcp_always_allow_enabled

    - `actor: APIActor or UserActor or UnauthenticatedUserActor or 9 more`

      - `APIActor object`

        - `type: optional "api_actor"`

          default: api_actor

        - `api_key_id: string`

        - `ip_address: string`

        - `user_agent: string`

      - `UserActor object`

        - `type: optional "user_actor"`

          default: user_actor

        - `email_address: string`

          format: email

        - `ip_address: string`

        - `user_agent: string`

        - `user_id: string`

      - `UnauthenticatedUserActor object`

        - `type: optional "unauthenticated_user_actor"`

          default: unauthenticated_user_actor

        - `ip_address: string`

        - `user_agent: string`

        - `unauthenticated_email_address: optional string or null`

          format: email

      - `AnthropicActor object`

        - `type: optional "anthropic_actor"`

          default: anthropic_actor

        - `email_address: optional string or null`

          format: email

      - `SystemActor object`

        Automated background processing performed by Anthropic systems, acting
        without a user or customer credential.

        - `type: optional "system_actor"`

          default: system_actor

        - `service: optional string or null`

          Name of the automated process that performed the action, when known.

      - `AgentActor object`

        An agent acting under its own identity rather than a user's.

        - `type: optional "agent_actor"`

          default: agent_actor

        - `agent_id: string`

          The agent's ID, such as "cagt_01HX...".

      - `AdminAPIKeyActor object`

        - `type: optional "admin_api_key_actor"`

          default: admin_api_key_actor

        - `admin_api_key_id: string`

        - `ip_address: string`

        - `user_agent: string`

      - `ServiceAccountActor object`

        - `type: optional "service_account_actor"`

          default: service_account_actor

        - `ip_address: string`

        - `service_account_id: string`

        - `user_agent: string`

      - `ScimDirectorySyncActor object`

        - `type: optional "scim_directory_sync_actor"`

          default: scim_directory_sync_actor

        - `directory_id: string`

        - `workos_event_id: string`

        - `idp_connection_type: optional string or null`

      - `FederatedIdentityActor object`

        A federated external workload authenticated via a verified OIDC token.

        Carries the verified issuer, subject, and audience claims from the
        presented JWT.

        - `type: optional "federated_identity_actor"`

          default: federated_identity_actor

        - `issuer: string`

        - `subject: string`

        - `audience: optional array of string`

        - `ip_address: optional string or null`

        - `user_agent: optional string or null`

      - `FederatedActor object`

        An external identity asserted by a trusted provider — a cloud-provider
        gateway or a customer-registered federation issuer — acting without an
        Anthropic-provisioned account or service account.

        - `type: optional "federated_actor"`

          default: federated_actor

        - `provider: Aws or Azure or Gcp or Oidc`

          - `Aws object`

            Asserting party: the AWS account the organization is bound to.

            - `type: optional "aws"`

              default: aws

            - `account_id: string`

            - `signed_principal: string`

              The AWS-signed ARN of the IAM principal that requested the token.

          - `Azure object`

            Asserting party: the Azure subscription the organization is bound to.

            - `type: optional "azure"`

              default: azure

            - `subscription_id: string`

          - `Gcp object`

            Asserting party: the GCP project the organization is bound to.

            - `type: optional "gcp"`

              default: gcp

            - `project_number: string`

          - `Oidc object`

            Asserting party: a customer-registered OIDC federation issuer.

            - `type: optional "oidc"`

              default: oidc

            - `issuer: optional string or null`

              The federation issuer's URL. Null when the presented credential failed verification.

        - `ip_address: optional string or null`

        - `subject: optional string or null`

          The provider's verified identifier for the caller; its form depends on the provider.

        - `user_agent: optional string or null`

      - `AttestedDeviceActor object`

        An attested mobile device authenticated via Apple App Attest.

        - `type: optional "attested_device_actor"`

          default: attested_device_actor

        - `external_client_id: string`

        - `kid_hash: string`

        - `ip_address: optional string or null`

        - `user_agent: optional string or null`

    - `id: optional string`

      Unique identifier for the activity e.g. 'activity_abcd1234'

    - `created_at: optional string`

      When this activity occurred.

      format: date-time

    - `organization_id: optional string or null`

      Organization ID this activity is associated with

    - `organization_uuid: optional string or null`

      Organization UUID where the activity occurred. Null when the activity is not tied to an organization (for example, login and logout events or calls to the Compliance API).

  - `OrgCoworkOtlpSettingsUpdated object`

    The organization's Cowork OpenTelemetry monitoring export settings were updated.

    - `type: optional "org_cowork_otlp_settings_updated"`

      default: org_cowork_otlp_settings_updated

    - `actor: APIActor or UserActor or UnauthenticatedUserActor or 9 more`

      - `APIActor object`

        - `type: optional "api_actor"`

          default: api_actor

        - `api_key_id: string`

        - `ip_address: string`

        - `user_agent: string`

      - `UserActor object`

        - `type: optional "user_actor"`

          default: user_actor

        - `email_address: string`

          format: email

        - `ip_address: string`

        - `user_agent: string`

        - `user_id: string`

      - `UnauthenticatedUserActor object`

        - `type: optional "unauthenticated_user_actor"`

          default: unauthenticated_user_actor

        - `ip_address: string`

        - `user_agent: string`

        - `unauthenticated_email_address: optional string or null`

          format: email

      - `AnthropicActor object`

        - `type: optional "anthropic_actor"`

          default: anthropic_actor

        - `email_address: optional string or null`

          format: email

      - `SystemActor object`

        Automated background processing performed by Anthropic systems, acting
        without a user or customer credential.

        - `type: optional "system_actor"`

          default: system_actor

        - `service: optional string or null`

          Name of the automated process that performed the action, when known.

      - `AgentActor object`

        An agent acting under its own identity rather than a user's.

        - `type: optional "agent_actor"`

          default: agent_actor

        - `agent_id: string`

          The agent's ID, such as "cagt_01HX...".

      - `AdminAPIKeyActor object`

        - `type: optional "admin_api_key_actor"`

          default: admin_api_key_actor

        - `admin_api_key_id: string`

        - `ip_address: string`

        - `user_agent: string`

      - `ServiceAccountActor object`

        - `type: optional "service_account_actor"`

          default: service_account_actor

        - `ip_address: string`

        - `service_account_id: string`

        - `user_agent: string`

      - `ScimDirectorySyncActor object`

        - `type: optional "scim_directory_sync_actor"`

          default: scim_directory_sync_actor

        - `directory_id: string`

        - `workos_event_id: string`

        - `idp_connection_type: optional string or null`

      - `FederatedIdentityActor object`

        A federated external workload authenticated via a verified OIDC token.

        Carries the verified issuer, subject, and audience claims from the
        presented JWT.

        - `type: optional "federated_identity_actor"`

          default: federated_identity_actor

        - `issuer: string`

        - `subject: string`

        - `audience: optional array of string`

        - `ip_address: optional string or null`

        - `user_agent: optional string or null`

      - `FederatedActor object`

        An external identity asserted by a trusted provider — a cloud-provider
        gateway or a customer-registered federation issuer — acting without an
        Anthropic-provisioned account or service account.

        - `type: optional "federated_actor"`

          default: federated_actor

        - `provider: Aws or Azure or Gcp or Oidc`

          - `Aws object`

            Asserting party: the AWS account the organization is bound to.

            - `type: optional "aws"`

              default: aws

            - `account_id: string`

            - `signed_principal: string`

              The AWS-signed ARN of the IAM principal that requested the token.

          - `Azure object`

            Asserting party: the Azure subscription the organization is bound to.

            - `type: optional "azure"`

              default: azure

            - `subscription_id: string`

          - `Gcp object`

            Asserting party: the GCP project the organization is bound to.

            - `type: optional "gcp"`

              default: gcp

            - `project_number: string`

          - `Oidc object`

            Asserting party: a customer-registered OIDC federation issuer.

            - `type: optional "oidc"`

              default: oidc

            - `issuer: optional string or null`

              The federation issuer's URL. Null when the presented credential failed verification.

        - `ip_address: optional string or null`

        - `subject: optional string or null`

          The provider's verified identifier for the caller; its form depends on the provider.

        - `user_agent: optional string or null`

      - `AttestedDeviceActor object`

        An attested mobile device authenticated via Apple App Attest.

        - `type: optional "attested_device_actor"`

          default: attested_device_actor

        - `external_client_id: string`

        - `kid_hash: string`

        - `ip_address: optional string or null`

        - `user_agent: optional string or null`

    - `id: optional string`

      Unique identifier for the activity e.g. 'activity_abcd1234'

    - `created_at: optional string`

      When this activity occurred.

      format: date-time

    - `new_otlp_content_capture: optional array of string or null`

      The organization's content-capture settings after the change, as a sorted list of category names. An empty list means content capture is explicitly turned off. Null if the settings are not set or were not modified by this update.

    - `new_otlp_endpoint: optional string or null`

      The OpenTelemetry export endpoint after the change, recorded as its scheme, host and port only (for example, `https://collector.example.com:4318`); the path, query string, user name and password are not recorded. An endpoint entered as only a host and port, without a scheme, is recorded as entered. An empty string means the endpoint was cleared. `<unparseable-url>` means the endpoint was entered in some other form, such as text that is not a URL or a URL whose port is not a number. The previous and new values can be the same even though the endpoint changed, for example when only its path changed. Null if the endpoint is unset or was not itself modified by this update.

    - `new_otlp_protocol: optional string or null`

      The OpenTelemetry export protocol after the change. Null if the protocol is unset or was not itself modified by this update.

    - `new_otlp_resource_attributes: optional string or null`

      The OpenTelemetry resource attributes after the change. `<redacted>` means the attributes were set and their value is not recorded. An empty string means the attributes were cleared. The previous and new values can both be `<redacted>` even though the attributes changed. Null if the attributes are unset or were not themselves modified by this update.

    - `organization_id: optional string or null`

      Organization ID this activity is associated with

    - `organization_uuid: optional string or null`

      Organization UUID where the activity occurred. Null when the activity is not tied to an organization (for example, login and logout events or calls to the Compliance API).

    - `otlp_headers_change: optional "cleared" or "set" or "unspecified" or null`

      Whether the OpenTelemetry export headers were set or cleared. 'set' is recorded for any non-empty submission, including resubmission of an unchanged value. Header values are never included.

      - `"cleared"`

      - `"set"`

      - `"unspecified"`

    - `previous_otlp_content_capture: optional array of string or null`

      The organization's content-capture settings before the change, as a sorted list of category names. An empty list means content capture is explicitly turned off. Null if the settings were not previously set or were not modified by this update.

    - `previous_otlp_endpoint: optional string or null`

      The OpenTelemetry export endpoint before the change, recorded as its scheme, host and port only (for example, `https://collector.example.com:4318`); the path, query string, user name and password are not recorded. An endpoint entered as only a host and port, without a scheme, is recorded as entered. An empty string means the endpoint had been cleared. `<unparseable-url>` means the endpoint was entered in some other form, such as text that is not a URL or a URL whose port is not a number. `<redacted>` means the endpoint was set and its value is not recorded. `<unavailable>` means that whether the endpoint was set is not recorded. The previous and new values can be the same even though the endpoint changed, for example when only its path changed. Null if the endpoint was previously unset or was not itself modified by this update.

    - `previous_otlp_protocol: optional string or null`

      The OpenTelemetry export protocol before the change. Null if the protocol was previously unset or was not itself modified by this update.

    - `previous_otlp_resource_attributes: optional string or null`

      The OpenTelemetry resource attributes before the change. `<redacted>` means the attributes were set and their value is not recorded. An empty string means the attributes had been cleared. `<unavailable>` means that whether the attributes were set is not recorded. The previous and new values can both be `<redacted>` even though the attributes changed. Null if the attributes were previously unset or were not themselves modified by this update.

  - `OrgCoworkRemoteDisabled object`

    Running Cowork in the cloud was disabled for the organization, so members can no longer run Cowork sessions in Anthropic-hosted remote environments.

    - `type: optional "org_cowork_remote_disabled"`

      default: org_cowork_remote_disabled

    - `actor: APIActor or UserActor or UnauthenticatedUserActor or 9 more`

      - `APIActor object`

        - `type: optional "api_actor"`

          default: api_actor

        - `api_key_id: string`

        - `ip_address: string`

        - `user_agent: string`

      - `UserActor object`

        - `type: optional "user_actor"`

          default: user_actor

        - `email_address: string`

          format: email

        - `ip_address: string`

        - `user_agent: string`

        - `user_id: string`

      - `UnauthenticatedUserActor object`

        - `type: optional "unauthenticated_user_actor"`

          default: unauthenticated_user_actor

        - `ip_address: string`

        - `user_agent: string`

        - `unauthenticated_email_address: optional string or null`

          format: email

      - `AnthropicActor object`

        - `type: optional "anthropic_actor"`

          default: anthropic_actor

        - `email_address: optional string or null`

          format: email

      - `SystemActor object`

        Automated background processing performed by Anthropic systems, acting
        without a user or customer credential.

        - `type: optional "system_actor"`

          default: system_actor

        - `service: optional string or null`

          Name of the automated process that performed the action, when known.

      - `AgentActor object`

        An agent acting under its own identity rather than a user's.

        - `type: optional "agent_actor"`

          default: agent_actor

        - `agent_id: string`

          The agent's ID, such as "cagt_01HX...".

      - `AdminAPIKeyActor object`

        - `type: optional "admin_api_key_actor"`

          default: admin_api_key_actor

        - `admin_api_key_id: string`

        - `ip_address: string`

        - `user_agent: string`

      - `ServiceAccountActor object`

        - `type: optional "service_account_actor"`

          default: service_account_actor

        - `ip_address: string`

        - `service_account_id: string`

        - `user_agent: string`

      - `ScimDirectorySyncActor object`

        - `type: optional "scim_directory_sync_actor"`

          default: scim_directory_sync_actor

        - `directory_id: string`

        - `workos_event_id: string`

        - `idp_connection_type: optional string or null`

      - `FederatedIdentityActor object`

        A federated external workload authenticated via a verified OIDC token.

        Carries the verified issuer, subject, and audience claims from the
        presented JWT.

        - `type: optional "federated_identity_actor"`

          default: federated_identity_actor

        - `issuer: string`

        - `subject: string`

        - `audience: optional array of string`

        - `ip_address: optional string or null`

        - `user_agent: optional string or null`

      - `FederatedActor object`

        An external identity asserted by a trusted provider — a cloud-provider
        gateway or a customer-registered federation issuer — acting without an
        Anthropic-provisioned account or service account.

        - `type: optional "federated_actor"`

          default: federated_actor

        - `provider: Aws or Azure or Gcp or Oidc`

          - `Aws object`

            Asserting party: the AWS account the organization is bound to.

            - `type: optional "aws"`

              default: aws

            - `account_id: string`

            - `signed_principal: string`

              The AWS-signed ARN of the IAM principal that requested the token.

          - `Azure object`

            Asserting party: the Azure subscription the organization is bound to.

            - `type: optional "azure"`

              default: azure

            - `subscription_id: string`

          - `Gcp object`

            Asserting party: the GCP project the organization is bound to.

            - `type: optional "gcp"`

              default: gcp

            - `project_number: string`

          - `Oidc object`

            Asserting party: a customer-registered OIDC federation issuer.

            - `type: optional "oidc"`

              default: oidc

            - `issuer: optional string or null`

              The federation issuer's URL. Null when the presented credential failed verification.

        - `ip_address: optional string or null`

        - `subject: optional string or null`

          The provider's verified identifier for the caller; its form depends on the provider.

        - `user_agent: optional string or null`

      - `AttestedDeviceActor object`

        An attested mobile device authenticated via Apple App Attest.

        - `type: optional "attested_device_actor"`

          default: attested_device_actor

        - `external_client_id: string`

        - `kid_hash: string`

        - `ip_address: optional string or null`

        - `user_agent: optional string or null`

    - `id: optional string`

      Unique identifier for the activity e.g. 'activity_abcd1234'

    - `created_at: optional string`

      When this activity occurred.

      format: date-time

    - `organization_id: optional string or null`

      Organization ID this activity is associated with

    - `organization_uuid: optional string or null`

      Organization UUID where the activity occurred. Null when the activity is not tied to an organization (for example, login and logout events or calls to the Compliance API).

  - `OrgCoworkRemoteEnabled object`

    Running Cowork in the cloud was enabled for the organization, allowing members to run Cowork sessions in Anthropic-hosted remote environments.

    - `type: optional "org_cowork_remote_enabled"`

      default: org_cowork_remote_enabled

    - `actor: APIActor or UserActor or UnauthenticatedUserActor or 9 more`

      - `APIActor object`

        - `type: optional "api_actor"`

          default: api_actor

        - `api_key_id: string`

        - `ip_address: string`

        - `user_agent: string`

      - `UserActor object`

        - `type: optional "user_actor"`

          default: user_actor

        - `email_address: string`

          format: email

        - `ip_address: string`

        - `user_agent: string`

        - `user_id: string`

      - `UnauthenticatedUserActor object`

        - `type: optional "unauthenticated_user_actor"`

          default: unauthenticated_user_actor

        - `ip_address: string`

        - `user_agent: string`

        - `unauthenticated_email_address: optional string or null`

          format: email

      - `AnthropicActor object`

        - `type: optional "anthropic_actor"`

          default: anthropic_actor

        - `email_address: optional string or null`

          format: email

      - `SystemActor object`

        Automated background processing performed by Anthropic systems, acting
        without a user or customer credential.

        - `type: optional "system_actor"`

          default: system_actor

        - `service: optional string or null`

          Name of the automated process that performed the action, when known.

      - `AgentActor object`

        An agent acting under its own identity rather than a user's.

        - `type: optional "agent_actor"`

          default: agent_actor

        - `agent_id: string`

          The agent's ID, such as "cagt_01HX...".

      - `AdminAPIKeyActor object`

        - `type: optional "admin_api_key_actor"`

          default: admin_api_key_actor

        - `admin_api_key_id: string`

        - `ip_address: string`

        - `user_agent: string`

      - `ServiceAccountActor object`

        - `type: optional "service_account_actor"`

          default: service_account_actor

        - `ip_address: string`

        - `service_account_id: string`

        - `user_agent: string`

      - `ScimDirectorySyncActor object`

        - `type: optional "scim_directory_sync_actor"`

          default: scim_directory_sync_actor

        - `directory_id: string`

        - `workos_event_id: string`

        - `idp_connection_type: optional string or null`

      - `FederatedIdentityActor object`

        A federated external workload authenticated via a verified OIDC token.

        Carries the verified issuer, subject, and audience claims from the
        presented JWT.

        - `type: optional "federated_identity_actor"`

          default: federated_identity_actor

        - `issuer: string`

        - `subject: string`

        - `audience: optional array of string`

        - `ip_address: optional string or null`

        - `user_agent: optional string or null`

      - `FederatedActor object`

        An external identity asserted by a trusted provider — a cloud-provider
        gateway or a customer-registered federation issuer — acting without an
        Anthropic-provisioned account or service account.

        - `type: optional "federated_actor"`

          default: federated_actor

        - `provider: Aws or Azure or Gcp or Oidc`

          - `Aws object`

            Asserting party: the AWS account the organization is bound to.

            - `type: optional "aws"`

              default: aws

            - `account_id: string`

            - `signed_principal: string`

              The AWS-signed ARN of the IAM principal that requested the token.

          - `Azure object`

            Asserting party: the Azure subscription the organization is bound to.

            - `type: optional "azure"`

              default: azure

            - `subscription_id: string`

          - `Gcp object`

            Asserting party: the GCP project the organization is bound to.

            - `type: optional "gcp"`

              default: gcp

            - `project_number: string`

          - `Oidc object`

            Asserting party: a customer-registered OIDC federation issuer.

            - `type: optional "oidc"`

              default: oidc

            - `issuer: optional string or null`

              The federation issuer's URL. Null when the presented credential failed verification.

        - `ip_address: optional string or null`

        - `subject: optional string or null`

          The provider's verified identifier for the caller; its form depends on the provider.

        - `user_agent: optional string or null`

      - `AttestedDeviceActor object`

        An attested mobile device authenticated via Apple App Attest.

        - `type: optional "attested_device_actor"`

          default: attested_device_actor

        - `external_client_id: string`

        - `kid_hash: string`

        - `ip_address: optional string or null`

        - `user_agent: optional string or null`

    - `id: optional string`

      Unique identifier for the activity e.g. 'activity_abcd1234'

    - `created_at: optional string`

      When this activity occurred.

      format: date-time

    - `organization_id: optional string or null`

      Organization ID this activity is associated with

    - `organization_uuid: optional string or null`

      Organization UUID where the activity occurred. Null when the activity is not tied to an organization (for example, login and logout events or calls to the Compliance API).

  - `OrgCreationBlocked object`

    Organization creation was blocked.

    - `type: optional "org_creation_blocked"`

      default: org_creation_blocked

    - `actor: APIActor or UserActor or UnauthenticatedUserActor or 9 more`

      - `APIActor object`

        - `type: optional "api_actor"`

          default: api_actor

        - `api_key_id: string`

        - `ip_address: string`

        - `user_agent: string`

      - `UserActor object`

        - `type: optional "user_actor"`

          default: user_actor

        - `email_address: string`

          format: email

        - `ip_address: string`

        - `user_agent: string`

        - `user_id: string`

      - `UnauthenticatedUserActor object`

        - `type: optional "unauthenticated_user_actor"`

          default: unauthenticated_user_actor

        - `ip_address: string`

        - `user_agent: string`

        - `unauthenticated_email_address: optional string or null`

          format: email

      - `AnthropicActor object`

        - `type: optional "anthropic_actor"`

          default: anthropic_actor

        - `email_address: optional string or null`

          format: email

      - `SystemActor object`

        Automated background processing performed by Anthropic systems, acting
        without a user or customer credential.

        - `type: optional "system_actor"`

          default: system_actor

        - `service: optional string or null`

          Name of the automated process that performed the action, when known.

      - `AgentActor object`

        An agent acting under its own identity rather than a user's.

        - `type: optional "agent_actor"`

          default: agent_actor

        - `agent_id: string`

          The agent's ID, such as "cagt_01HX...".

      - `AdminAPIKeyActor object`

        - `type: optional "admin_api_key_actor"`

          default: admin_api_key_actor

        - `admin_api_key_id: string`

        - `ip_address: string`

        - `user_agent: string`

      - `ServiceAccountActor object`

        - `type: optional "service_account_actor"`

          default: service_account_actor

        - `ip_address: string`

        - `service_account_id: string`

        - `user_agent: string`

      - `ScimDirectorySyncActor object`

        - `type: optional "scim_directory_sync_actor"`

          default: scim_directory_sync_actor

        - `directory_id: string`

        - `workos_event_id: string`

        - `idp_connection_type: optional string or null`

      - `FederatedIdentityActor object`

        A federated external workload authenticated via a verified OIDC token.

        Carries the verified issuer, subject, and audience claims from the
        presented JWT.

        - `type: optional "federated_identity_actor"`

          default: federated_identity_actor

        - `issuer: string`

        - `subject: string`

        - `audience: optional array of string`

        - `ip_address: optional string or null`

        - `user_agent: optional string or null`

      - `FederatedActor object`

        An external identity asserted by a trusted provider — a cloud-provider
        gateway or a customer-registered federation issuer — acting without an
        Anthropic-provisioned account or service account.

        - `type: optional "federated_actor"`

          default: federated_actor

        - `provider: Aws or Azure or Gcp or Oidc`

          - `Aws object`

            Asserting party: the AWS account the organization is bound to.

            - `type: optional "aws"`

              default: aws

            - `account_id: string`

            - `signed_principal: string`

              The AWS-signed ARN of the IAM principal that requested the token.

          - `Azure object`

            Asserting party: the Azure subscription the organization is bound to.

            - `type: optional "azure"`

              default: azure

            - `subscription_id: string`

          - `Gcp object`

            Asserting party: the GCP project the organization is bound to.

            - `type: optional "gcp"`

              default: gcp

            - `project_number: string`

          - `Oidc object`

            Asserting party: a customer-registered OIDC federation issuer.

            - `type: optional "oidc"`

              default: oidc

            - `issuer: optional string or null`

              The federation issuer's URL. Null when the presented credential failed verification.

        - `ip_address: optional string or null`

        - `subject: optional string or null`

          The provider's verified identifier for the caller; its form depends on the provider.

        - `user_agent: optional string or null`

      - `AttestedDeviceActor object`

        An attested mobile device authenticated via Apple App Attest.

        - `type: optional "attested_device_actor"`

          default: attested_device_actor

        - `external_client_id: string`

        - `kid_hash: string`

        - `ip_address: optional string or null`

        - `user_agent: optional string or null`

    - `id: optional string`

      Unique identifier for the activity e.g. 'activity_abcd1234'

    - `created_at: optional string`

      When this activity occurred.

      format: date-time

    - `organization_id: optional string or null`

      Organization ID this activity is associated with

    - `organization_uuid: optional string or null`

      Organization UUID where the activity occurred. Null when the activity is not tied to an organization (for example, login and logout events or calls to the Compliance API).

    - `reason: optional string or null`

      "blocked" when the organization started preventing users with an email address at one of its verified domains from creating new organizations, "unblocked" when it stopped.

  - `OrgDataExportAccessed object`

    Organization data export file was accessed/downloaded via signed URL.

    - `type: optional "org_data_export_accessed"`

      default: org_data_export_accessed

    - `actor: APIActor or UserActor or UnauthenticatedUserActor or 9 more`

      - `APIActor object`

        - `type: optional "api_actor"`

          default: api_actor

        - `api_key_id: string`

        - `ip_address: string`

        - `user_agent: string`

      - `UserActor object`

        - `type: optional "user_actor"`

          default: user_actor

        - `email_address: string`

          format: email

        - `ip_address: string`

        - `user_agent: string`

        - `user_id: string`

      - `UnauthenticatedUserActor object`

        - `type: optional "unauthenticated_user_actor"`

          default: unauthenticated_user_actor

        - `ip_address: string`

        - `user_agent: string`

        - `unauthenticated_email_address: optional string or null`

          format: email

      - `AnthropicActor object`

        - `type: optional "anthropic_actor"`

          default: anthropic_actor

        - `email_address: optional string or null`

          format: email

      - `SystemActor object`

        Automated background processing performed by Anthropic systems, acting
        without a user or customer credential.

        - `type: optional "system_actor"`

          default: system_actor

        - `service: optional string or null`

          Name of the automated process that performed the action, when known.

      - `AgentActor object`

        An agent acting under its own identity rather than a user's.

        - `type: optional "agent_actor"`

          default: agent_actor

        - `agent_id: string`

          The agent's ID, such as "cagt_01HX...".

      - `AdminAPIKeyActor object`

        - `type: optional "admin_api_key_actor"`

          default: admin_api_key_actor

        - `admin_api_key_id: string`

        - `ip_address: string`

        - `user_agent: string`

      - `ServiceAccountActor object`

        - `type: optional "service_account_actor"`

          default: service_account_actor

        - `ip_address: string`

        - `service_account_id: string`

        - `user_agent: string`

      - `ScimDirectorySyncActor object`

        - `type: optional "scim_directory_sync_actor"`

          default: scim_directory_sync_actor

        - `directory_id: string`

        - `workos_event_id: string`

        - `idp_connection_type: optional string or null`

      - `FederatedIdentityActor object`

        A federated external workload authenticated via a verified OIDC token.

        Carries the verified issuer, subject, and audience claims from the
        presented JWT.

        - `type: optional "federated_identity_actor"`

          default: federated_identity_actor

        - `issuer: string`

        - `subject: string`

        - `audience: optional array of string`

        - `ip_address: optional string or null`

        - `user_agent: optional string or null`

      - `FederatedActor object`

        An external identity asserted by a trusted provider — a cloud-provider
        gateway or a customer-registered federation issuer — acting without an
        Anthropic-provisioned account or service account.

        - `type: optional "federated_actor"`

          default: federated_actor

        - `provider: Aws or Azure or Gcp or Oidc`

          - `Aws object`

            Asserting party: the AWS account the organization is bound to.

            - `type: optional "aws"`

              default: aws

            - `account_id: string`

            - `signed_principal: string`

              The AWS-signed ARN of the IAM principal that requested the token.

          - `Azure object`

            Asserting party: the Azure subscription the organization is bound to.

            - `type: optional "azure"`

              default: azure

            - `subscription_id: string`

          - `Gcp object`

            Asserting party: the GCP project the organization is bound to.

            - `type: optional "gcp"`

              default: gcp

            - `project_number: string`

          - `Oidc object`

            Asserting party: a customer-registered OIDC federation issuer.

            - `type: optional "oidc"`

              default: oidc

            - `issuer: optional string or null`

              The federation issuer's URL. Null when the presented credential failed verification.

        - `ip_address: optional string or null`

        - `subject: optional string or null`

          The provider's verified identifier for the caller; its form depends on the provider.

        - `user_agent: optional string or null`

      - `AttestedDeviceActor object`

        An attested mobile device authenticated via Apple App Attest.

        - `type: optional "attested_device_actor"`

          default: attested_device_actor

        - `external_client_id: string`

        - `kid_hash: string`

        - `ip_address: optional string or null`

        - `user_agent: optional string or null`

    - `id: optional string`

      Unique identifier for the activity e.g. 'activity_abcd1234'

    - `created_at: optional string`

      When this activity occurred.

      format: date-time

    - `export_type: optional "conversations" or "unspecified" or "workbench" or null`

      Which data set was downloaded. Absent on records written before this field was introduced.

      - `"conversations"`

      - `"unspecified"`

      - `"workbench"`

    - `organization_id: optional string or null`

      Organization ID this activity is associated with

    - `organization_uuid: optional string or null`

      Organization UUID where the activity occurred. Null when the activity is not tied to an organization (for example, login and logout events or calls to the Compliance API).

    - `scope: optional "member_own_data" or "unspecified" or null`

      Breadth of the export: 'member_own_data' when it holds only the requesting member's own data. Absent on every other export, and on records written before this field was introduced.

      - `"member_own_data"`

      - `"unspecified"`

  - `OrgDataExportCompleted object`

    Organization data export was completed.

    - `type: optional "org_data_export_completed"`

      default: org_data_export_completed

    - `actor: APIActor or UserActor or UnauthenticatedUserActor or 9 more`

      - `APIActor object`

        - `type: optional "api_actor"`

          default: api_actor

        - `api_key_id: string`

        - `ip_address: string`

        - `user_agent: string`

      - `UserActor object`

        - `type: optional "user_actor"`

          default: user_actor

        - `email_address: string`

          format: email

        - `ip_address: string`

        - `user_agent: string`

        - `user_id: string`

      - `UnauthenticatedUserActor object`

        - `type: optional "unauthenticated_user_actor"`

          default: unauthenticated_user_actor

        - `ip_address: string`

        - `user_agent: string`

        - `unauthenticated_email_address: optional string or null`

          format: email

      - `AnthropicActor object`

        - `type: optional "anthropic_actor"`

          default: anthropic_actor

        - `email_address: optional string or null`

          format: email

      - `SystemActor object`

        Automated background processing performed by Anthropic systems, acting
        without a user or customer credential.

        - `type: optional "system_actor"`

          default: system_actor

        - `service: optional string or null`

          Name of the automated process that performed the action, when known.

      - `AgentActor object`

        An agent acting under its own identity rather than a user's.

        - `type: optional "agent_actor"`

          default: agent_actor

        - `agent_id: string`

          The agent's ID, such as "cagt_01HX...".

      - `AdminAPIKeyActor object`

        - `type: optional "admin_api_key_actor"`

          default: admin_api_key_actor

        - `admin_api_key_id: string`

        - `ip_address: string`

        - `user_agent: string`

      - `ServiceAccountActor object`

        - `type: optional "service_account_actor"`

          default: service_account_actor

        - `ip_address: string`

        - `service_account_id: string`

        - `user_agent: string`

      - `ScimDirectorySyncActor object`

        - `type: optional "scim_directory_sync_actor"`

          default: scim_directory_sync_actor

        - `directory_id: string`

        - `workos_event_id: string`

        - `idp_connection_type: optional string or null`

      - `FederatedIdentityActor object`

        A federated external workload authenticated via a verified OIDC token.

        Carries the verified issuer, subject, and audience claims from the
        presented JWT.

        - `type: optional "federated_identity_actor"`

          default: federated_identity_actor

        - `issuer: string`

        - `subject: string`

        - `audience: optional array of string`

        - `ip_address: optional string or null`

        - `user_agent: optional string or null`

      - `FederatedActor object`

        An external identity asserted by a trusted provider — a cloud-provider
        gateway or a customer-registered federation issuer — acting without an
        Anthropic-provisioned account or service account.

        - `type: optional "federated_actor"`

          default: federated_actor

        - `provider: Aws or Azure or Gcp or Oidc`

          - `Aws object`

            Asserting party: the AWS account the organization is bound to.

            - `type: optional "aws"`

              default: aws

            - `account_id: string`

            - `signed_principal: string`

              The AWS-signed ARN of the IAM principal that requested the token.

          - `Azure object`

            Asserting party: the Azure subscription the organization is bound to.

            - `type: optional "azure"`

              default: azure

            - `subscription_id: string`

          - `Gcp object`

            Asserting party: the GCP project the organization is bound to.

            - `type: optional "gcp"`

              default: gcp

            - `project_number: string`

          - `Oidc object`

            Asserting party: a customer-registered OIDC federation issuer.

            - `type: optional "oidc"`

              default: oidc

            - `issuer: optional string or null`

              The federation issuer's URL. Null when the presented credential failed verification.

        - `ip_address: optional string or null`

        - `subject: optional string or null`

          The provider's verified identifier for the caller; its form depends on the provider.

        - `user_agent: optional string or null`

      - `AttestedDeviceActor object`

        An attested mobile device authenticated via Apple App Attest.

        - `type: optional "attested_device_actor"`

          default: attested_device_actor

        - `external_client_id: string`

        - `kid_hash: string`

        - `ip_address: optional string or null`

        - `user_agent: optional string or null`

    - `id: optional string`

      Unique identifier for the activity e.g. 'activity_abcd1234'

    - `created_at: optional string`

      When this activity occurred.

      format: date-time

    - `export_type: optional "conversations" or "unspecified" or "workbench" or null`

      Which data set was exported. Absent on records written before this field was introduced.

      - `"conversations"`

      - `"unspecified"`

      - `"workbench"`

    - `organization_id: optional string or null`

      Organization ID this activity is associated with

    - `organization_uuid: optional string or null`

      Organization UUID where the activity occurred. Null when the activity is not tied to an organization (for example, login and logout events or calls to the Compliance API).

    - `scope: optional "member_own_data" or "unspecified" or null`

      Breadth of the export: 'member_own_data' when it holds only the requesting member's own data. Absent on every other export, and on records written before this field was introduced.

      - `"member_own_data"`

      - `"unspecified"`

  - `OrgDataExportStarted object`

    Organization data export was started.

    - `type: optional "org_data_export_started"`

      default: org_data_export_started

    - `actor: APIActor or UserActor or UnauthenticatedUserActor or 9 more`

      - `APIActor object`

        - `type: optional "api_actor"`

          default: api_actor

        - `api_key_id: string`

        - `ip_address: string`

        - `user_agent: string`

      - `UserActor object`

        - `type: optional "user_actor"`

          default: user_actor

        - `email_address: string`

          format: email

        - `ip_address: string`

        - `user_agent: string`

        - `user_id: string`

      - `UnauthenticatedUserActor object`

        - `type: optional "unauthenticated_user_actor"`

          default: unauthenticated_user_actor

        - `ip_address: string`

        - `user_agent: string`

        - `unauthenticated_email_address: optional string or null`

          format: email

      - `AnthropicActor object`

        - `type: optional "anthropic_actor"`

          default: anthropic_actor

        - `email_address: optional string or null`

          format: email

      - `SystemActor object`

        Automated background processing performed by Anthropic systems, acting
        without a user or customer credential.

        - `type: optional "system_actor"`

          default: system_actor

        - `service: optional string or null`

          Name of the automated process that performed the action, when known.

      - `AgentActor object`

        An agent acting under its own identity rather than a user's.

        - `type: optional "agent_actor"`

          default: agent_actor

        - `agent_id: string`

          The agent's ID, such as "cagt_01HX...".

      - `AdminAPIKeyActor object`

        - `type: optional "admin_api_key_actor"`

          default: admin_api_key_actor

        - `admin_api_key_id: string`

        - `ip_address: string`

        - `user_agent: string`

      - `ServiceAccountActor object`

        - `type: optional "service_account_actor"`

          default: service_account_actor

        - `ip_address: string`

        - `service_account_id: string`

        - `user_agent: string`

      - `ScimDirectorySyncActor object`

        - `type: optional "scim_directory_sync_actor"`

          default: scim_directory_sync_actor

        - `directory_id: string`

        - `workos_event_id: string`

        - `idp_connection_type: optional string or null`

      - `FederatedIdentityActor object`

        A federated external workload authenticated via a verified OIDC token.

        Carries the verified issuer, subject, and audience claims from the
        presented JWT.

        - `type: optional "federated_identity_actor"`

          default: federated_identity_actor

        - `issuer: string`

        - `subject: string`

        - `audience: optional array of string`

        - `ip_address: optional string or null`

        - `user_agent: optional string or null`

      - `FederatedActor object`

        An external identity asserted by a trusted provider — a cloud-provider
        gateway or a customer-registered federation issuer — acting without an
        Anthropic-provisioned account or service account.

        - `type: optional "federated_actor"`

          default: federated_actor

        - `provider: Aws or Azure or Gcp or Oidc`

          - `Aws object`

            Asserting party: the AWS account the organization is bound to.

            - `type: optional "aws"`

              default: aws

            - `account_id: string`

            - `signed_principal: string`

              The AWS-signed ARN of the IAM principal that requested the token.

          - `Azure object`

            Asserting party: the Azure subscription the organization is bound to.

            - `type: optional "azure"`

              default: azure

            - `subscription_id: string`

          - `Gcp object`

            Asserting party: the GCP project the organization is bound to.

            - `type: optional "gcp"`

              default: gcp

            - `project_number: string`

          - `Oidc object`

            Asserting party: a customer-registered OIDC federation issuer.

            - `type: optional "oidc"`

              default: oidc

            - `issuer: optional string or null`

              The federation issuer's URL. Null when the presented credential failed verification.

        - `ip_address: optional string or null`

        - `subject: optional string or null`

          The provider's verified identifier for the caller; its form depends on the provider.

        - `user_agent: optional string or null`

      - `AttestedDeviceActor object`

        An attested mobile device authenticated via Apple App Attest.

        - `type: optional "attested_device_actor"`

          default: attested_device_actor

        - `external_client_id: string`

        - `kid_hash: string`

        - `ip_address: optional string or null`

        - `user_agent: optional string or null`

    - `id: optional string`

      Unique identifier for the activity e.g. 'activity_abcd1234'

    - `created_at: optional string`

      When this activity occurred.

      format: date-time

    - `export_type: optional "conversations" or "unspecified" or "workbench" or null`

      Which data set was exported. Absent on records written before this field was introduced.

      - `"conversations"`

      - `"unspecified"`

      - `"workbench"`

    - `organization_id: optional string or null`

      Organization ID this activity is associated with

    - `organization_uuid: optional string or null`

      Organization UUID where the activity occurred. Null when the activity is not tied to an organization (for example, login and logout events or calls to the Compliance API).

    - `scope: optional "member_own_data" or "organization" or "unspecified" or null`

      Breadth of the export: 'member_own_data' when it holds only the requesting member's own data. Absent on every other export, and on records written before this field was introduced.

      - `"member_own_data"`

      - `"organization"`

      - `"unspecified"`

  - `OrgDataResidencyUpdated object`

    The organization's inference data residency settings were updated.

    - `type: optional "org_data_residency_updated"`

      default: org_data_residency_updated

    - `actor: APIActor or UserActor or UnauthenticatedUserActor or 9 more`

      - `APIActor object`

        - `type: optional "api_actor"`

          default: api_actor

        - `api_key_id: string`

        - `ip_address: string`

        - `user_agent: string`

      - `UserActor object`

        - `type: optional "user_actor"`

          default: user_actor

        - `email_address: string`

          format: email

        - `ip_address: string`

        - `user_agent: string`

        - `user_id: string`

      - `UnauthenticatedUserActor object`

        - `type: optional "unauthenticated_user_actor"`

          default: unauthenticated_user_actor

        - `ip_address: string`

        - `user_agent: string`

        - `unauthenticated_email_address: optional string or null`

          format: email

      - `AnthropicActor object`

        - `type: optional "anthropic_actor"`

          default: anthropic_actor

        - `email_address: optional string or null`

          format: email

      - `SystemActor object`

        Automated background processing performed by Anthropic systems, acting
        without a user or customer credential.

        - `type: optional "system_actor"`

          default: system_actor

        - `service: optional string or null`

          Name of the automated process that performed the action, when known.

      - `AgentActor object`

        An agent acting under its own identity rather than a user's.

        - `type: optional "agent_actor"`

          default: agent_actor

        - `agent_id: string`

          The agent's ID, such as "cagt_01HX...".

      - `AdminAPIKeyActor object`

        - `type: optional "admin_api_key_actor"`

          default: admin_api_key_actor

        - `admin_api_key_id: string`

        - `ip_address: string`

        - `user_agent: string`

      - `ServiceAccountActor object`

        - `type: optional "service_account_actor"`

          default: service_account_actor

        - `ip_address: string`

        - `service_account_id: string`

        - `user_agent: string`

      - `ScimDirectorySyncActor object`

        - `type: optional "scim_directory_sync_actor"`

          default: scim_directory_sync_actor

        - `directory_id: string`

        - `workos_event_id: string`

        - `idp_connection_type: optional string or null`

      - `FederatedIdentityActor object`

        A federated external workload authenticated via a verified OIDC token.

        Carries the verified issuer, subject, and audience claims from the
        presented JWT.

        - `type: optional "federated_identity_actor"`

          default: federated_identity_actor

        - `issuer: string`

        - `subject: string`

        - `audience: optional array of string`

        - `ip_address: optional string or null`

        - `user_agent: optional string or null`

      - `FederatedActor object`

        An external identity asserted by a trusted provider — a cloud-provider
        gateway or a customer-registered federation issuer — acting without an
        Anthropic-provisioned account or service account.

        - `type: optional "federated_actor"`

          default: federated_actor

        - `provider: Aws or Azure or Gcp or Oidc`

          - `Aws object`

            Asserting party: the AWS account the organization is bound to.

            - `type: optional "aws"`

              default: aws

            - `account_id: string`

            - `signed_principal: string`

              The AWS-signed ARN of the IAM principal that requested the token.

          - `Azure object`

            Asserting party: the Azure subscription the organization is bound to.

            - `type: optional "azure"`

              default: azure

            - `subscription_id: string`

          - `Gcp object`

            Asserting party: the GCP project the organization is bound to.

            - `type: optional "gcp"`

              default: gcp

            - `project_number: string`

          - `Oidc object`

            Asserting party: a customer-registered OIDC federation issuer.

            - `type: optional "oidc"`

              default: oidc

            - `issuer: optional string or null`

              The federation issuer's URL. Null when the presented credential failed verification.

        - `ip_address: optional string or null`

        - `subject: optional string or null`

          The provider's verified identifier for the caller; its form depends on the provider.

        - `user_agent: optional string or null`

      - `AttestedDeviceActor object`

        An attested mobile device authenticated via Apple App Attest.

        - `type: optional "attested_device_actor"`

          default: attested_device_actor

        - `external_client_id: string`

        - `kid_hash: string`

        - `ip_address: optional string or null`

        - `user_agent: optional string or null`

    - `id: optional string`

      Unique identifier for the activity e.g. 'activity_abcd1234'

    - `created_at: optional string`

      When this activity occurred.

      format: date-time

    - `organization_id: optional string or null`

      Organization ID this activity is associated with

    - `organization_uuid: optional string or null`

      Organization UUID where the activity occurred. Null when the activity is not tied to an organization (for example, login and logout events or calls to the Compliance API).

    - `updates: optional array of object`

      The field-level changes applied in this update

      - `type: "allowed_inference_geos" or "default_inference_geo" or "unspecified"`

        The data residency setting that changed

        - `"allowed_inference_geos"`

        - `"default_inference_geo"`

        - `"unspecified"`

      - `current_value: optional string or null`

        Setting value immediately after this change. For allowed_inference_geos: a comma-separated list of geo codes (e.g. 'global,us'), or the literal 'unrestricted'. For default_inference_geo: a single geo code.

      - `previous_value: optional string or null`

        Setting value immediately before this change. For allowed_inference_geos: a comma-separated list of geo codes (e.g. 'global,us'), or the literal 'unrestricted'. For default_inference_geo: a single geo code.

  - `OrgDeletedViaBulk object`

    Organization was deleted via bulk operation.

    - `type: optional "org_deleted_via_bulk"`

      default: org_deleted_via_bulk

    - `actor: APIActor or UserActor or UnauthenticatedUserActor or 9 more`

      - `APIActor object`

        - `type: optional "api_actor"`

          default: api_actor

        - `api_key_id: string`

        - `ip_address: string`

        - `user_agent: string`

      - `UserActor object`

        - `type: optional "user_actor"`

          default: user_actor

        - `email_address: string`

          format: email

        - `ip_address: string`

        - `user_agent: string`

        - `user_id: string`

      - `UnauthenticatedUserActor object`

        - `type: optional "unauthenticated_user_actor"`

          default: unauthenticated_user_actor

        - `ip_address: string`

        - `user_agent: string`

        - `unauthenticated_email_address: optional string or null`

          format: email

      - `AnthropicActor object`

        - `type: optional "anthropic_actor"`

          default: anthropic_actor

        - `email_address: optional string or null`

          format: email

      - `SystemActor object`

        Automated background processing performed by Anthropic systems, acting
        without a user or customer credential.

        - `type: optional "system_actor"`

          default: system_actor

        - `service: optional string or null`

          Name of the automated process that performed the action, when known.

      - `AgentActor object`

        An agent acting under its own identity rather than a user's.

        - `type: optional "agent_actor"`

          default: agent_actor

        - `agent_id: string`

          The agent's ID, such as "cagt_01HX...".

      - `AdminAPIKeyActor object`

        - `type: optional "admin_api_key_actor"`

          default: admin_api_key_actor

        - `admin_api_key_id: string`

        - `ip_address: string`

        - `user_agent: string`

      - `ServiceAccountActor object`

        - `type: optional "service_account_actor"`

          default: service_account_actor

        - `ip_address: string`

        - `service_account_id: string`

        - `user_agent: string`

      - `ScimDirectorySyncActor object`

        - `type: optional "scim_directory_sync_actor"`

          default: scim_directory_sync_actor

        - `directory_id: string`

        - `workos_event_id: string`

        - `idp_connection_type: optional string or null`

      - `FederatedIdentityActor object`

        A federated external workload authenticated via a verified OIDC token.

        Carries the verified issuer, subject, and audience claims from the
        presented JWT.

        - `type: optional "federated_identity_actor"`

          default: federated_identity_actor

        - `issuer: string`

        - `subject: string`

        - `audience: optional array of string`

        - `ip_address: optional string or null`

        - `user_agent: optional string or null`

      - `FederatedActor object`

        An external identity asserted by a trusted provider — a cloud-provider
        gateway or a customer-registered federation issuer — acting without an
        Anthropic-provisioned account or service account.

        - `type: optional "federated_actor"`

          default: federated_actor

        - `provider: Aws or Azure or Gcp or Oidc`

          - `Aws object`

            Asserting party: the AWS account the organization is bound to.

            - `type: optional "aws"`

              default: aws

            - `account_id: string`

            - `signed_principal: string`

              The AWS-signed ARN of the IAM principal that requested the token.

          - `Azure object`

            Asserting party: the Azure subscription the organization is bound to.

            - `type: optional "azure"`

              default: azure

            - `subscription_id: string`

          - `Gcp object`

            Asserting party: the GCP project the organization is bound to.

            - `type: optional "gcp"`

              default: gcp

            - `project_number: string`

          - `Oidc object`

            Asserting party: a customer-registered OIDC federation issuer.

            - `type: optional "oidc"`

              default: oidc

            - `issuer: optional string or null`

              The federation issuer's URL. Null when the presented credential failed verification.

        - `ip_address: optional string or null`

        - `subject: optional string or null`

          The provider's verified identifier for the caller; its form depends on the provider.

        - `user_agent: optional string or null`

      - `AttestedDeviceActor object`

        An attested mobile device authenticated via Apple App Attest.

        - `type: optional "attested_device_actor"`

          default: attested_device_actor

        - `external_client_id: string`

        - `kid_hash: string`

        - `ip_address: optional string or null`

        - `user_agent: optional string or null`

    - `id: optional string`

      Unique identifier for the activity e.g. 'activity_abcd1234'

    - `created_at: optional string`

      When this activity occurred.

      format: date-time

    - `organization_id: optional string or null`

      Organization ID this activity is associated with

    - `organization_uuid: optional string or null`

      Organization UUID where the activity occurred. Null when the activity is not tied to an organization (for example, login and logout events or calls to the Compliance API).

  - `OrgDeletionRequested object`

    Organization deletion was requested.

    - `type: optional "org_deletion_requested"`

      default: org_deletion_requested

    - `actor: APIActor or UserActor or UnauthenticatedUserActor or 9 more`

      - `APIActor object`

        - `type: optional "api_actor"`

          default: api_actor

        - `api_key_id: string`

        - `ip_address: string`

        - `user_agent: string`

      - `UserActor object`

        - `type: optional "user_actor"`

          default: user_actor

        - `email_address: string`

          format: email

        - `ip_address: string`

        - `user_agent: string`

        - `user_id: string`

      - `UnauthenticatedUserActor object`

        - `type: optional "unauthenticated_user_actor"`

          default: unauthenticated_user_actor

        - `ip_address: string`

        - `user_agent: string`

        - `unauthenticated_email_address: optional string or null`

          format: email

      - `AnthropicActor object`

        - `type: optional "anthropic_actor"`

          default: anthropic_actor

        - `email_address: optional string or null`

          format: email

      - `SystemActor object`

        Automated background processing performed by Anthropic systems, acting
        without a user or customer credential.

        - `type: optional "system_actor"`

          default: system_actor

        - `service: optional string or null`

          Name of the automated process that performed the action, when known.

      - `AgentActor object`

        An agent acting under its own identity rather than a user's.

        - `type: optional "agent_actor"`

          default: agent_actor

        - `agent_id: string`

          The agent's ID, such as "cagt_01HX...".

      - `AdminAPIKeyActor object`

        - `type: optional "admin_api_key_actor"`

          default: admin_api_key_actor

        - `admin_api_key_id: string`

        - `ip_address: string`

        - `user_agent: string`

      - `ServiceAccountActor object`

        - `type: optional "service_account_actor"`

          default: service_account_actor

        - `ip_address: string`

        - `service_account_id: string`

        - `user_agent: string`

      - `ScimDirectorySyncActor object`

        - `type: optional "scim_directory_sync_actor"`

          default: scim_directory_sync_actor

        - `directory_id: string`

        - `workos_event_id: string`

        - `idp_connection_type: optional string or null`

      - `FederatedIdentityActor object`

        A federated external workload authenticated via a verified OIDC token.

        Carries the verified issuer, subject, and audience claims from the
        presented JWT.

        - `type: optional "federated_identity_actor"`

          default: federated_identity_actor

        - `issuer: string`

        - `subject: string`

        - `audience: optional array of string`

        - `ip_address: optional string or null`

        - `user_agent: optional string or null`

      - `FederatedActor object`

        An external identity asserted by a trusted provider — a cloud-provider
        gateway or a customer-registered federation issuer — acting without an
        Anthropic-provisioned account or service account.

        - `type: optional "federated_actor"`

          default: federated_actor

        - `provider: Aws or Azure or Gcp or Oidc`

          - `Aws object`

            Asserting party: the AWS account the organization is bound to.

            - `type: optional "aws"`

              default: aws

            - `account_id: string`

            - `signed_principal: string`

              The AWS-signed ARN of the IAM principal that requested the token.

          - `Azure object`

            Asserting party: the Azure subscription the organization is bound to.

            - `type: optional "azure"`

              default: azure

            - `subscription_id: string`

          - `Gcp object`

            Asserting party: the GCP project the organization is bound to.

            - `type: optional "gcp"`

              default: gcp

            - `project_number: string`

          - `Oidc object`

            Asserting party: a customer-registered OIDC federation issuer.

            - `type: optional "oidc"`

              default: oidc

            - `issuer: optional string or null`

              The federation issuer's URL. Null when the presented credential failed verification.

        - `ip_address: optional string or null`

        - `subject: optional string or null`

          The provider's verified identifier for the caller; its form depends on the provider.

        - `user_agent: optional string or null`

      - `AttestedDeviceActor object`

        An attested mobile device authenticated via Apple App Attest.

        - `type: optional "attested_device_actor"`

          default: attested_device_actor

        - `external_client_id: string`

        - `kid_hash: string`

        - `ip_address: optional string or null`

        - `user_agent: optional string or null`

    - `id: optional string`

      Unique identifier for the activity e.g. 'activity_abcd1234'

    - `created_at: optional string`

      When this activity occurred.

      format: date-time

    - `organization_id: optional string or null`

      Organization ID this activity is associated with

    - `organization_uuid: optional string or null`

      Organization UUID where the activity occurred. Null when the activity is not tied to an organization (for example, login and logout events or calls to the Compliance API).

  - `OrgDirectoryResyncCompleted object`

    Organization directory resync completed successfully.

    - `type: optional "org_directory_resync_completed"`

      default: org_directory_resync_completed

    - `actor: APIActor or UserActor or UnauthenticatedUserActor or 9 more`

      - `APIActor object`

        - `type: optional "api_actor"`

          default: api_actor

        - `api_key_id: string`

        - `ip_address: string`

        - `user_agent: string`

      - `UserActor object`

        - `type: optional "user_actor"`

          default: user_actor

        - `email_address: string`

          format: email

        - `ip_address: string`

        - `user_agent: string`

        - `user_id: string`

      - `UnauthenticatedUserActor object`

        - `type: optional "unauthenticated_user_actor"`

          default: unauthenticated_user_actor

        - `ip_address: string`

        - `user_agent: string`

        - `unauthenticated_email_address: optional string or null`

          format: email

      - `AnthropicActor object`

        - `type: optional "anthropic_actor"`

          default: anthropic_actor

        - `email_address: optional string or null`

          format: email

      - `SystemActor object`

        Automated background processing performed by Anthropic systems, acting
        without a user or customer credential.

        - `type: optional "system_actor"`

          default: system_actor

        - `service: optional string or null`

          Name of the automated process that performed the action, when known.

      - `AgentActor object`

        An agent acting under its own identity rather than a user's.

        - `type: optional "agent_actor"`

          default: agent_actor

        - `agent_id: string`

          The agent's ID, such as "cagt_01HX...".

      - `AdminAPIKeyActor object`

        - `type: optional "admin_api_key_actor"`

          default: admin_api_key_actor

        - `admin_api_key_id: string`

        - `ip_address: string`

        - `user_agent: string`

      - `ServiceAccountActor object`

        - `type: optional "service_account_actor"`

          default: service_account_actor

        - `ip_address: string`

        - `service_account_id: string`

        - `user_agent: string`

      - `ScimDirectorySyncActor object`

        - `type: optional "scim_directory_sync_actor"`

          default: scim_directory_sync_actor

        - `directory_id: string`

        - `workos_event_id: string`

        - `idp_connection_type: optional string or null`

      - `FederatedIdentityActor object`

        A federated external workload authenticated via a verified OIDC token.

        Carries the verified issuer, subject, and audience claims from the
        presented JWT.

        - `type: optional "federated_identity_actor"`

          default: federated_identity_actor

        - `issuer: string`

        - `subject: string`

        - `audience: optional array of string`

        - `ip_address: optional string or null`

        - `user_agent: optional string or null`

      - `FederatedActor object`

        An external identity asserted by a trusted provider — a cloud-provider
        gateway or a customer-registered federation issuer — acting without an
        Anthropic-provisioned account or service account.

        - `type: optional "federated_actor"`

          default: federated_actor

        - `provider: Aws or Azure or Gcp or Oidc`

          - `Aws object`

            Asserting party: the AWS account the organization is bound to.

            - `type: optional "aws"`

              default: aws

            - `account_id: string`

            - `signed_principal: string`

              The AWS-signed ARN of the IAM principal that requested the token.

          - `Azure object`

            Asserting party: the Azure subscription the organization is bound to.

            - `type: optional "azure"`

              default: azure

            - `subscription_id: string`

          - `Gcp object`

            Asserting party: the GCP project the organization is bound to.

            - `type: optional "gcp"`

              default: gcp

            - `project_number: string`

          - `Oidc object`

            Asserting party: a customer-registered OIDC federation issuer.

            - `type: optional "oidc"`

              default: oidc

            - `issuer: optional string or null`

              The federation issuer's URL. Null when the presented credential failed verification.

        - `ip_address: optional string or null`

        - `subject: optional string or null`

          The provider's verified identifier for the caller; its form depends on the provider.

        - `user_agent: optional string or null`

      - `AttestedDeviceActor object`

        An attested mobile device authenticated via Apple App Attest.

        - `type: optional "attested_device_actor"`

          default: attested_device_actor

        - `external_client_id: string`

        - `kid_hash: string`

        - `ip_address: optional string or null`

        - `user_agent: optional string or null`

    - `resync_uuid: string`

      UUID identifying the directory resync run that completed.

    - `id: optional string`

      Unique identifier for the activity e.g. 'activity_abcd1234'

    - `created_at: optional string`

      When this activity occurred.

      format: date-time

    - `organization_id: optional string or null`

      Organization ID this activity is associated with

    - `organization_uuid: optional string or null`

      Organization UUID where the activity occurred. Null when the activity is not tied to an organization (for example, login and logout events or calls to the Compliance API).

  - `OrgDirectoryResyncFailed object`

    Organization directory resync failed.

    - `type: optional "org_directory_resync_failed"`

      default: org_directory_resync_failed

    - `actor: APIActor or UserActor or UnauthenticatedUserActor or 9 more`

      - `APIActor object`

        - `type: optional "api_actor"`

          default: api_actor

        - `api_key_id: string`

        - `ip_address: string`

        - `user_agent: string`

      - `UserActor object`

        - `type: optional "user_actor"`

          default: user_actor

        - `email_address: string`

          format: email

        - `ip_address: string`

        - `user_agent: string`

        - `user_id: string`

      - `UnauthenticatedUserActor object`

        - `type: optional "unauthenticated_user_actor"`

          default: unauthenticated_user_actor

        - `ip_address: string`

        - `user_agent: string`

        - `unauthenticated_email_address: optional string or null`

          format: email

      - `AnthropicActor object`

        - `type: optional "anthropic_actor"`

          default: anthropic_actor

        - `email_address: optional string or null`

          format: email

      - `SystemActor object`

        Automated background processing performed by Anthropic systems, acting
        without a user or customer credential.

        - `type: optional "system_actor"`

          default: system_actor

        - `service: optional string or null`

          Name of the automated process that performed the action, when known.

      - `AgentActor object`

        An agent acting under its own identity rather than a user's.

        - `type: optional "agent_actor"`

          default: agent_actor

        - `agent_id: string`

          The agent's ID, such as "cagt_01HX...".

      - `AdminAPIKeyActor object`

        - `type: optional "admin_api_key_actor"`

          default: admin_api_key_actor

        - `admin_api_key_id: string`

        - `ip_address: string`

        - `user_agent: string`

      - `ServiceAccountActor object`

        - `type: optional "service_account_actor"`

          default: service_account_actor

        - `ip_address: string`

        - `service_account_id: string`

        - `user_agent: string`

      - `ScimDirectorySyncActor object`

        - `type: optional "scim_directory_sync_actor"`

          default: scim_directory_sync_actor

        - `directory_id: string`

        - `workos_event_id: string`

        - `idp_connection_type: optional string or null`

      - `FederatedIdentityActor object`

        A federated external workload authenticated via a verified OIDC token.

        Carries the verified issuer, subject, and audience claims from the
        presented JWT.

        - `type: optional "federated_identity_actor"`

          default: federated_identity_actor

        - `issuer: string`

        - `subject: string`

        - `audience: optional array of string`

        - `ip_address: optional string or null`

        - `user_agent: optional string or null`

      - `FederatedActor object`

        An external identity asserted by a trusted provider — a cloud-provider
        gateway or a customer-registered federation issuer — acting without an
        Anthropic-provisioned account or service account.

        - `type: optional "federated_actor"`

          default: federated_actor

        - `provider: Aws or Azure or Gcp or Oidc`

          - `Aws object`

            Asserting party: the AWS account the organization is bound to.

            - `type: optional "aws"`

              default: aws

            - `account_id: string`

            - `signed_principal: string`

              The AWS-signed ARN of the IAM principal that requested the token.

          - `Azure object`

            Asserting party: the Azure subscription the organization is bound to.

            - `type: optional "azure"`

              default: azure

            - `subscription_id: string`

          - `Gcp object`

            Asserting party: the GCP project the organization is bound to.

            - `type: optional "gcp"`

              default: gcp

            - `project_number: string`

          - `Oidc object`

            Asserting party: a customer-registered OIDC federation issuer.

            - `type: optional "oidc"`

              default: oidc

            - `issuer: optional string or null`

              The federation issuer's URL. Null when the presented credential failed verification.

        - `ip_address: optional string or null`

        - `subject: optional string or null`

          The provider's verified identifier for the caller; its form depends on the provider.

        - `user_agent: optional string or null`

      - `AttestedDeviceActor object`

        An attested mobile device authenticated via Apple App Attest.

        - `type: optional "attested_device_actor"`

          default: attested_device_actor

        - `external_client_id: string`

        - `kid_hash: string`

        - `ip_address: optional string or null`

        - `user_agent: optional string or null`

    - `resync_uuid: string`

      UUID identifying the directory resync run that failed.

    - `id: optional string`

      Unique identifier for the activity e.g. 'activity_abcd1234'

    - `created_at: optional string`

      When this activity occurred.

      format: date-time

    - `organization_id: optional string or null`

      Organization ID this activity is associated with

    - `organization_uuid: optional string or null`

      Organization UUID where the activity occurred. Null when the activity is not tied to an organization (for example, login and logout events or calls to the Compliance API).

  - `OrgDirectoryResyncStarted object`

    Organization directory resync was started asynchronously.

    - `type: optional "org_directory_resync_started"`

      default: org_directory_resync_started

    - `actor: APIActor or UserActor or UnauthenticatedUserActor or 9 more`

      - `APIActor object`

        - `type: optional "api_actor"`

          default: api_actor

        - `api_key_id: string`

        - `ip_address: string`

        - `user_agent: string`

      - `UserActor object`

        - `type: optional "user_actor"`

          default: user_actor

        - `email_address: string`

          format: email

        - `ip_address: string`

        - `user_agent: string`

        - `user_id: string`

      - `UnauthenticatedUserActor object`

        - `type: optional "unauthenticated_user_actor"`

          default: unauthenticated_user_actor

        - `ip_address: string`

        - `user_agent: string`

        - `unauthenticated_email_address: optional string or null`

          format: email

      - `AnthropicActor object`

        - `type: optional "anthropic_actor"`

          default: anthropic_actor

        - `email_address: optional string or null`

          format: email

      - `SystemActor object`

        Automated background processing performed by Anthropic systems, acting
        without a user or customer credential.

        - `type: optional "system_actor"`

          default: system_actor

        - `service: optional string or null`

          Name of the automated process that performed the action, when known.

      - `AgentActor object`

        An agent acting under its own identity rather than a user's.

        - `type: optional "agent_actor"`

          default: agent_actor

        - `agent_id: string`

          The agent's ID, such as "cagt_01HX...".

      - `AdminAPIKeyActor object`

        - `type: optional "admin_api_key_actor"`

          default: admin_api_key_actor

        - `admin_api_key_id: string`

        - `ip_address: string`

        - `user_agent: string`

      - `ServiceAccountActor object`

        - `type: optional "service_account_actor"`

          default: service_account_actor

        - `ip_address: string`

        - `service_account_id: string`

        - `user_agent: string`

      - `ScimDirectorySyncActor object`

        - `type: optional "scim_directory_sync_actor"`

          default: scim_directory_sync_actor

        - `directory_id: string`

        - `workos_event_id: string`

        - `idp_connection_type: optional string or null`

      - `FederatedIdentityActor object`

        A federated external workload authenticated via a verified OIDC token.

        Carries the verified issuer, subject, and audience claims from the
        presented JWT.

        - `type: optional "federated_identity_actor"`

          default: federated_identity_actor

        - `issuer: string`

        - `subject: string`

        - `audience: optional array of string`

        - `ip_address: optional string or null`

        - `user_agent: optional string or null`

      - `FederatedActor object`

        An external identity asserted by a trusted provider — a cloud-provider
        gateway or a customer-registered federation issuer — acting without an
        Anthropic-provisioned account or service account.

        - `type: optional "federated_actor"`

          default: federated_actor

        - `provider: Aws or Azure or Gcp or Oidc`

          - `Aws object`

            Asserting party: the AWS account the organization is bound to.

            - `type: optional "aws"`

              default: aws

            - `account_id: string`

            - `signed_principal: string`

              The AWS-signed ARN of the IAM principal that requested the token.

          - `Azure object`

            Asserting party: the Azure subscription the organization is bound to.

            - `type: optional "azure"`

              default: azure

            - `subscription_id: string`

          - `Gcp object`

            Asserting party: the GCP project the organization is bound to.

            - `type: optional "gcp"`

              default: gcp

            - `project_number: string`

          - `Oidc object`

            Asserting party: a customer-registered OIDC federation issuer.

            - `type: optional "oidc"`

              default: oidc

            - `issuer: optional string or null`

              The federation issuer's URL. Null when the presented credential failed verification.

        - `ip_address: optional string or null`

        - `subject: optional string or null`

          The provider's verified identifier for the caller; its form depends on the provider.

        - `user_agent: optional string or null`

      - `AttestedDeviceActor object`

        An attested mobile device authenticated via Apple App Attest.

        - `type: optional "attested_device_actor"`

          default: attested_device_actor

        - `external_client_id: string`

        - `kid_hash: string`

        - `ip_address: optional string or null`

        - `user_agent: optional string or null`

    - `resync_uuid: string`

      UUID identifying this directory resync run

    - `id: optional string`

      Unique identifier for the activity e.g. 'activity_abcd1234'

    - `created_at: optional string`

      When this activity occurred.

      format: date-time

    - `organization_id: optional string or null`

      Organization ID this activity is associated with

    - `organization_uuid: optional string or null`

      Organization UUID where the activity occurred. Null when the activity is not tied to an organization (for example, login and logout events or calls to the Compliance API).

    - `sync_destinations: optional array of string`

      Sync destinations the resync targets (for example, accounts and rbac)

  - `OrgDirectorySyncActivated object`

    Organization directory sync was activated.

    - `type: optional "org_directory_sync_activated"`

      default: org_directory_sync_activated

    - `actor: APIActor or UserActor or UnauthenticatedUserActor or 9 more`

      - `APIActor object`

        - `type: optional "api_actor"`

          default: api_actor

        - `api_key_id: string`

        - `ip_address: string`

        - `user_agent: string`

      - `UserActor object`

        - `type: optional "user_actor"`

          default: user_actor

        - `email_address: string`

          format: email

        - `ip_address: string`

        - `user_agent: string`

        - `user_id: string`

      - `UnauthenticatedUserActor object`

        - `type: optional "unauthenticated_user_actor"`

          default: unauthenticated_user_actor

        - `ip_address: string`

        - `user_agent: string`

        - `unauthenticated_email_address: optional string or null`

          format: email

      - `AnthropicActor object`

        - `type: optional "anthropic_actor"`

          default: anthropic_actor

        - `email_address: optional string or null`

          format: email

      - `SystemActor object`

        Automated background processing performed by Anthropic systems, acting
        without a user or customer credential.

        - `type: optional "system_actor"`

          default: system_actor

        - `service: optional string or null`

          Name of the automated process that performed the action, when known.

      - `AgentActor object`

        An agent acting under its own identity rather than a user's.

        - `type: optional "agent_actor"`

          default: agent_actor

        - `agent_id: string`

          The agent's ID, such as "cagt_01HX...".

      - `AdminAPIKeyActor object`

        - `type: optional "admin_api_key_actor"`

          default: admin_api_key_actor

        - `admin_api_key_id: string`

        - `ip_address: string`

        - `user_agent: string`

      - `ServiceAccountActor object`

        - `type: optional "service_account_actor"`

          default: service_account_actor

        - `ip_address: string`

        - `service_account_id: string`

        - `user_agent: string`

      - `ScimDirectorySyncActor object`

        - `type: optional "scim_directory_sync_actor"`

          default: scim_directory_sync_actor

        - `directory_id: string`

        - `workos_event_id: string`

        - `idp_connection_type: optional string or null`

      - `FederatedIdentityActor object`

        A federated external workload authenticated via a verified OIDC token.

        Carries the verified issuer, subject, and audience claims from the
        presented JWT.

        - `type: optional "federated_identity_actor"`

          default: federated_identity_actor

        - `issuer: string`

        - `subject: string`

        - `audience: optional array of string`

        - `ip_address: optional string or null`

        - `user_agent: optional string or null`

      - `FederatedActor object`

        An external identity asserted by a trusted provider — a cloud-provider
        gateway or a customer-registered federation issuer — acting without an
        Anthropic-provisioned account or service account.

        - `type: optional "federated_actor"`

          default: federated_actor

        - `provider: Aws or Azure or Gcp or Oidc`

          - `Aws object`

            Asserting party: the AWS account the organization is bound to.

            - `type: optional "aws"`

              default: aws

            - `account_id: string`

            - `signed_principal: string`

              The AWS-signed ARN of the IAM principal that requested the token.

          - `Azure object`

            Asserting party: the Azure subscription the organization is bound to.

            - `type: optional "azure"`

              default: azure

            - `subscription_id: string`

          - `Gcp object`

            Asserting party: the GCP project the organization is bound to.

            - `type: optional "gcp"`

              default: gcp

            - `project_number: string`

          - `Oidc object`

            Asserting party: a customer-registered OIDC federation issuer.

            - `type: optional "oidc"`

              default: oidc

            - `issuer: optional string or null`

              The federation issuer's URL. Null when the presented credential failed verification.

        - `ip_address: optional string or null`

        - `subject: optional string or null`

          The provider's verified identifier for the caller; its form depends on the provider.

        - `user_agent: optional string or null`

      - `AttestedDeviceActor object`

        An attested mobile device authenticated via Apple App Attest.

        - `type: optional "attested_device_actor"`

          default: attested_device_actor

        - `external_client_id: string`

        - `kid_hash: string`

        - `ip_address: optional string or null`

        - `user_agent: optional string or null`

    - `id: optional string`

      Unique identifier for the activity e.g. 'activity_abcd1234'

    - `created_at: optional string`

      When this activity occurred.

      format: date-time

    - `organization_id: optional string or null`

      Organization ID this activity is associated with

    - `organization_uuid: optional string or null`

      Organization UUID where the activity occurred. Null when the activity is not tied to an organization (for example, login and logout events or calls to the Compliance API).

  - `OrgDirectorySyncAddInitiated object`

    Organization directory sync setup was initiated.

    - `type: optional "org_directory_sync_add_initiated"`

      default: org_directory_sync_add_initiated

    - `actor: APIActor or UserActor or UnauthenticatedUserActor or 9 more`

      - `APIActor object`

        - `type: optional "api_actor"`

          default: api_actor

        - `api_key_id: string`

        - `ip_address: string`

        - `user_agent: string`

      - `UserActor object`

        - `type: optional "user_actor"`

          default: user_actor

        - `email_address: string`

          format: email

        - `ip_address: string`

        - `user_agent: string`

        - `user_id: string`

      - `UnauthenticatedUserActor object`

        - `type: optional "unauthenticated_user_actor"`

          default: unauthenticated_user_actor

        - `ip_address: string`

        - `user_agent: string`

        - `unauthenticated_email_address: optional string or null`

          format: email

      - `AnthropicActor object`

        - `type: optional "anthropic_actor"`

          default: anthropic_actor

        - `email_address: optional string or null`

          format: email

      - `SystemActor object`

        Automated background processing performed by Anthropic systems, acting
        without a user or customer credential.

        - `type: optional "system_actor"`

          default: system_actor

        - `service: optional string or null`

          Name of the automated process that performed the action, when known.

      - `AgentActor object`

        An agent acting under its own identity rather than a user's.

        - `type: optional "agent_actor"`

          default: agent_actor

        - `agent_id: string`

          The agent's ID, such as "cagt_01HX...".

      - `AdminAPIKeyActor object`

        - `type: optional "admin_api_key_actor"`

          default: admin_api_key_actor

        - `admin_api_key_id: string`

        - `ip_address: string`

        - `user_agent: string`

      - `ServiceAccountActor object`

        - `type: optional "service_account_actor"`

          default: service_account_actor

        - `ip_address: string`

        - `service_account_id: string`

        - `user_agent: string`

      - `ScimDirectorySyncActor object`

        - `type: optional "scim_directory_sync_actor"`

          default: scim_directory_sync_actor

        - `directory_id: string`

        - `workos_event_id: string`

        - `idp_connection_type: optional string or null`

      - `FederatedIdentityActor object`

        A federated external workload authenticated via a verified OIDC token.

        Carries the verified issuer, subject, and audience claims from the
        presented JWT.

        - `type: optional "federated_identity_actor"`

          default: federated_identity_actor

        - `issuer: string`

        - `subject: string`

        - `audience: optional array of string`

        - `ip_address: optional string or null`

        - `user_agent: optional string or null`

      - `FederatedActor object`

        An external identity asserted by a trusted provider — a cloud-provider
        gateway or a customer-registered federation issuer — acting without an
        Anthropic-provisioned account or service account.

        - `type: optional "federated_actor"`

          default: federated_actor

        - `provider: Aws or Azure or Gcp or Oidc`

          - `Aws object`

            Asserting party: the AWS account the organization is bound to.

            - `type: optional "aws"`

              default: aws

            - `account_id: string`

            - `signed_principal: string`

              The AWS-signed ARN of the IAM principal that requested the token.

          - `Azure object`

            Asserting party: the Azure subscription the organization is bound to.

            - `type: optional "azure"`

              default: azure

            - `subscription_id: string`

          - `Gcp object`

            Asserting party: the GCP project the organization is bound to.

            - `type: optional "gcp"`

              default: gcp

            - `project_number: string`

          - `Oidc object`

            Asserting party: a customer-registered OIDC federation issuer.

            - `type: optional "oidc"`

              default: oidc

            - `issuer: optional string or null`

              The federation issuer's URL. Null when the presented credential failed verification.

        - `ip_address: optional string or null`

        - `subject: optional string or null`

          The provider's verified identifier for the caller; its form depends on the provider.

        - `user_agent: optional string or null`

      - `AttestedDeviceActor object`

        An attested mobile device authenticated via Apple App Attest.

        - `type: optional "attested_device_actor"`

          default: attested_device_actor

        - `external_client_id: string`

        - `kid_hash: string`

        - `ip_address: optional string or null`

        - `user_agent: optional string or null`

    - `id: optional string`

      Unique identifier for the activity e.g. 'activity_abcd1234'

    - `created_at: optional string`

      When this activity occurred.

      format: date-time

    - `organization_id: optional string or null`

      Organization ID this activity is associated with

    - `organization_uuid: optional string or null`

      Organization UUID where the activity occurred. Null when the activity is not tied to an organization (for example, login and logout events or calls to the Compliance API).

  - `OrgDirectorySyncDeleted object`

    Organization directory sync was deleted.

    - `type: optional "org_directory_sync_deleted"`

      default: org_directory_sync_deleted

    - `actor: APIActor or UserActor or UnauthenticatedUserActor or 9 more`

      - `APIActor object`

        - `type: optional "api_actor"`

          default: api_actor

        - `api_key_id: string`

        - `ip_address: string`

        - `user_agent: string`

      - `UserActor object`

        - `type: optional "user_actor"`

          default: user_actor

        - `email_address: string`

          format: email

        - `ip_address: string`

        - `user_agent: string`

        - `user_id: string`

      - `UnauthenticatedUserActor object`

        - `type: optional "unauthenticated_user_actor"`

          default: unauthenticated_user_actor

        - `ip_address: string`

        - `user_agent: string`

        - `unauthenticated_email_address: optional string or null`

          format: email

      - `AnthropicActor object`

        - `type: optional "anthropic_actor"`

          default: anthropic_actor

        - `email_address: optional string or null`

          format: email

      - `SystemActor object`

        Automated background processing performed by Anthropic systems, acting
        without a user or customer credential.

        - `type: optional "system_actor"`

          default: system_actor

        - `service: optional string or null`

          Name of the automated process that performed the action, when known.

      - `AgentActor object`

        An agent acting under its own identity rather than a user's.

        - `type: optional "agent_actor"`

          default: agent_actor

        - `agent_id: string`

          The agent's ID, such as "cagt_01HX...".

      - `AdminAPIKeyActor object`

        - `type: optional "admin_api_key_actor"`

          default: admin_api_key_actor

        - `admin_api_key_id: string`

        - `ip_address: string`

        - `user_agent: string`

      - `ServiceAccountActor object`

        - `type: optional "service_account_actor"`

          default: service_account_actor

        - `ip_address: string`

        - `service_account_id: string`

        - `user_agent: string`

      - `ScimDirectorySyncActor object`

        - `type: optional "scim_directory_sync_actor"`

          default: scim_directory_sync_actor

        - `directory_id: string`

        - `workos_event_id: string`

        - `idp_connection_type: optional string or null`

      - `FederatedIdentityActor object`

        A federated external workload authenticated via a verified OIDC token.

        Carries the verified issuer, subject, and audience claims from the
        presented JWT.

        - `type: optional "federated_identity_actor"`

          default: federated_identity_actor

        - `issuer: string`

        - `subject: string`

        - `audience: optional array of string`

        - `ip_address: optional string or null`

        - `user_agent: optional string or null`

      - `FederatedActor object`

        An external identity asserted by a trusted provider — a cloud-provider
        gateway or a customer-registered federation issuer — acting without an
        Anthropic-provisioned account or service account.

        - `type: optional "federated_actor"`

          default: federated_actor

        - `provider: Aws or Azure or Gcp or Oidc`

          - `Aws object`

            Asserting party: the AWS account the organization is bound to.

            - `type: optional "aws"`

              default: aws

            - `account_id: string`

            - `signed_principal: string`

              The AWS-signed ARN of the IAM principal that requested the token.

          - `Azure object`

            Asserting party: the Azure subscription the organization is bound to.

            - `type: optional "azure"`

              default: azure

            - `subscription_id: string`

          - `Gcp object`

            Asserting party: the GCP project the organization is bound to.

            - `type: optional "gcp"`

              default: gcp

            - `project_number: string`

          - `Oidc object`

            Asserting party: a customer-registered OIDC federation issuer.

            - `type: optional "oidc"`

              default: oidc

            - `issuer: optional string or null`

              The federation issuer's URL. Null when the presented credential failed verification.

        - `ip_address: optional string or null`

        - `subject: optional string or null`

          The provider's verified identifier for the caller; its form depends on the provider.

        - `user_agent: optional string or null`

      - `AttestedDeviceActor object`

        An attested mobile device authenticated via Apple App Attest.

        - `type: optional "attested_device_actor"`

          default: attested_device_actor

        - `external_client_id: string`

        - `kid_hash: string`

        - `ip_address: optional string or null`

        - `user_agent: optional string or null`

    - `id: optional string`

      Unique identifier for the activity e.g. 'activity_abcd1234'

    - `created_at: optional string`

      When this activity occurred.

      format: date-time

    - `organization_id: optional string or null`

      Organization ID this activity is associated with

    - `organization_uuid: optional string or null`

      Organization UUID where the activity occurred. Null when the activity is not tied to an organization (for example, login and logout events or calls to the Compliance API).

  - `OrgDiscoverabilityDisabled object`

    Admin disabled organization discoverability.

    - `type: optional "org_discoverability_disabled"`

      default: org_discoverability_disabled

    - `actor: APIActor or UserActor or UnauthenticatedUserActor or 9 more`

      - `APIActor object`

        - `type: optional "api_actor"`

          default: api_actor

        - `api_key_id: string`

        - `ip_address: string`

        - `user_agent: string`

      - `UserActor object`

        - `type: optional "user_actor"`

          default: user_actor

        - `email_address: string`

          format: email

        - `ip_address: string`

        - `user_agent: string`

        - `user_id: string`

      - `UnauthenticatedUserActor object`

        - `type: optional "unauthenticated_user_actor"`

          default: unauthenticated_user_actor

        - `ip_address: string`

        - `user_agent: string`

        - `unauthenticated_email_address: optional string or null`

          format: email

      - `AnthropicActor object`

        - `type: optional "anthropic_actor"`

          default: anthropic_actor

        - `email_address: optional string or null`

          format: email

      - `SystemActor object`

        Automated background processing performed by Anthropic systems, acting
        without a user or customer credential.

        - `type: optional "system_actor"`

          default: system_actor

        - `service: optional string or null`

          Name of the automated process that performed the action, when known.

      - `AgentActor object`

        An agent acting under its own identity rather than a user's.

        - `type: optional "agent_actor"`

          default: agent_actor

        - `agent_id: string`

          The agent's ID, such as "cagt_01HX...".

      - `AdminAPIKeyActor object`

        - `type: optional "admin_api_key_actor"`

          default: admin_api_key_actor

        - `admin_api_key_id: string`

        - `ip_address: string`

        - `user_agent: string`

      - `ServiceAccountActor object`

        - `type: optional "service_account_actor"`

          default: service_account_actor

        - `ip_address: string`

        - `service_account_id: string`

        - `user_agent: string`

      - `ScimDirectorySyncActor object`

        - `type: optional "scim_directory_sync_actor"`

          default: scim_directory_sync_actor

        - `directory_id: string`

        - `workos_event_id: string`

        - `idp_connection_type: optional string or null`

      - `FederatedIdentityActor object`

        A federated external workload authenticated via a verified OIDC token.

        Carries the verified issuer, subject, and audience claims from the
        presented JWT.

        - `type: optional "federated_identity_actor"`

          default: federated_identity_actor

        - `issuer: string`

        - `subject: string`

        - `audience: optional array of string`

        - `ip_address: optional string or null`

        - `user_agent: optional string or null`

      - `FederatedActor object`

        An external identity asserted by a trusted provider — a cloud-provider
        gateway or a customer-registered federation issuer — acting without an
        Anthropic-provisioned account or service account.

        - `type: optional "federated_actor"`

          default: federated_actor

        - `provider: Aws or Azure or Gcp or Oidc`

          - `Aws object`

            Asserting party: the AWS account the organization is bound to.

            - `type: optional "aws"`

              default: aws

            - `account_id: string`

            - `signed_principal: string`

              The AWS-signed ARN of the IAM principal that requested the token.

          - `Azure object`

            Asserting party: the Azure subscription the organization is bound to.

            - `type: optional "azure"`

              default: azure

            - `subscription_id: string`

          - `Gcp object`

            Asserting party: the GCP project the organization is bound to.

            - `type: optional "gcp"`

              default: gcp

            - `project_number: string`

          - `Oidc object`

            Asserting party: a customer-registered OIDC federation issuer.

            - `type: optional "oidc"`

              default: oidc

            - `issuer: optional string or null`

              The federation issuer's URL. Null when the presented credential failed verification.

        - `ip_address: optional string or null`

        - `subject: optional string or null`

          The provider's verified identifier for the caller; its form depends on the provider.

        - `user_agent: optional string or null`

      - `AttestedDeviceActor object`

        An attested mobile device authenticated via Apple App Attest.

        - `type: optional "attested_device_actor"`

          default: attested_device_actor

        - `external_client_id: string`

        - `kid_hash: string`

        - `ip_address: optional string or null`

        - `user_agent: optional string or null`

    - `id: optional string`

      Unique identifier for the activity e.g. 'activity_abcd1234'

    - `created_at: optional string`

      When this activity occurred.

      format: date-time

    - `organization_id: optional string or null`

      Organization ID this activity is associated with

    - `organization_uuid: optional string or null`

      Organization UUID where the activity occurred. Null when the activity is not tied to an organization (for example, login and logout events or calls to the Compliance API).

  - `OrgDiscoverabilityEnabled object`

    Admin enabled organization discoverability.

    - `type: optional "org_discoverability_enabled"`

      default: org_discoverability_enabled

    - `actor: APIActor or UserActor or UnauthenticatedUserActor or 9 more`

      - `APIActor object`

        - `type: optional "api_actor"`

          default: api_actor

        - `api_key_id: string`

        - `ip_address: string`

        - `user_agent: string`

      - `UserActor object`

        - `type: optional "user_actor"`

          default: user_actor

        - `email_address: string`

          format: email

        - `ip_address: string`

        - `user_agent: string`

        - `user_id: string`

      - `UnauthenticatedUserActor object`

        - `type: optional "unauthenticated_user_actor"`

          default: unauthenticated_user_actor

        - `ip_address: string`

        - `user_agent: string`

        - `unauthenticated_email_address: optional string or null`

          format: email

      - `AnthropicActor object`

        - `type: optional "anthropic_actor"`

          default: anthropic_actor

        - `email_address: optional string or null`

          format: email

      - `SystemActor object`

        Automated background processing performed by Anthropic systems, acting
        without a user or customer credential.

        - `type: optional "system_actor"`

          default: system_actor

        - `service: optional string or null`

          Name of the automated process that performed the action, when known.

      - `AgentActor object`

        An agent acting under its own identity rather than a user's.

        - `type: optional "agent_actor"`

          default: agent_actor

        - `agent_id: string`

          The agent's ID, such as "cagt_01HX...".

      - `AdminAPIKeyActor object`

        - `type: optional "admin_api_key_actor"`

          default: admin_api_key_actor

        - `admin_api_key_id: string`

        - `ip_address: string`

        - `user_agent: string`

      - `ServiceAccountActor object`

        - `type: optional "service_account_actor"`

          default: service_account_actor

        - `ip_address: string`

        - `service_account_id: string`

        - `user_agent: string`

      - `ScimDirectorySyncActor object`

        - `type: optional "scim_directory_sync_actor"`

          default: scim_directory_sync_actor

        - `directory_id: string`

        - `workos_event_id: string`

        - `idp_connection_type: optional string or null`

      - `FederatedIdentityActor object`

        A federated external workload authenticated via a verified OIDC token.

        Carries the verified issuer, subject, and audience claims from the
        presented JWT.

        - `type: optional "federated_identity_actor"`

          default: federated_identity_actor

        - `issuer: string`

        - `subject: string`

        - `audience: optional array of string`

        - `ip_address: optional string or null`

        - `user_agent: optional string or null`

      - `FederatedActor object`

        An external identity asserted by a trusted provider — a cloud-provider
        gateway or a customer-registered federation issuer — acting without an
        Anthropic-provisioned account or service account.

        - `type: optional "federated_actor"`

          default: federated_actor

        - `provider: Aws or Azure or Gcp or Oidc`

          - `Aws object`

            Asserting party: the AWS account the organization is bound to.

            - `type: optional "aws"`

              default: aws

            - `account_id: string`

            - `signed_principal: string`

              The AWS-signed ARN of the IAM principal that requested the token.

          - `Azure object`

            Asserting party: the Azure subscription the organization is bound to.

            - `type: optional "azure"`

              default: azure

            - `subscription_id: string`

          - `Gcp object`

            Asserting party: the GCP project the organization is bound to.

            - `type: optional "gcp"`

              default: gcp

            - `project_number: string`

          - `Oidc object`

            Asserting party: a customer-registered OIDC federation issuer.

            - `type: optional "oidc"`

              default: oidc

            - `issuer: optional string or null`

              The federation issuer's URL. Null when the presented credential failed verification.

        - `ip_address: optional string or null`

        - `subject: optional string or null`

          The provider's verified identifier for the caller; its form depends on the provider.

        - `user_agent: optional string or null`

      - `AttestedDeviceActor object`

        An attested mobile device authenticated via Apple App Attest.

        - `type: optional "attested_device_actor"`

          default: attested_device_actor

        - `external_client_id: string`

        - `kid_hash: string`

        - `ip_address: optional string or null`

        - `user_agent: optional string or null`

    - `id: optional string`

      Unique identifier for the activity e.g. 'activity_abcd1234'

    - `created_at: optional string`

      When this activity occurred.

      format: date-time

    - `organization_id: optional string or null`

      Organization ID this activity is associated with

    - `organization_uuid: optional string or null`

      Organization UUID where the activity occurred. Null when the activity is not tied to an organization (for example, login and logout events or calls to the Compliance API).

  - `OrgDiscoverabilitySettingsUpdated object`

    Admin updated organization discoverability settings.

    - `type: optional "org_discoverability_settings_updated"`

      default: org_discoverability_settings_updated

    - `actor: APIActor or UserActor or UnauthenticatedUserActor or 9 more`

      - `APIActor object`

        - `type: optional "api_actor"`

          default: api_actor

        - `api_key_id: string`

        - `ip_address: string`

        - `user_agent: string`

      - `UserActor object`

        - `type: optional "user_actor"`

          default: user_actor

        - `email_address: string`

          format: email

        - `ip_address: string`

        - `user_agent: string`

        - `user_id: string`

      - `UnauthenticatedUserActor object`

        - `type: optional "unauthenticated_user_actor"`

          default: unauthenticated_user_actor

        - `ip_address: string`

        - `user_agent: string`

        - `unauthenticated_email_address: optional string or null`

          format: email

      - `AnthropicActor object`

        - `type: optional "anthropic_actor"`

          default: anthropic_actor

        - `email_address: optional string or null`

          format: email

      - `SystemActor object`

        Automated background processing performed by Anthropic systems, acting
        without a user or customer credential.

        - `type: optional "system_actor"`

          default: system_actor

        - `service: optional string or null`

          Name of the automated process that performed the action, when known.

      - `AgentActor object`

        An agent acting under its own identity rather than a user's.

        - `type: optional "agent_actor"`

          default: agent_actor

        - `agent_id: string`

          The agent's ID, such as "cagt_01HX...".

      - `AdminAPIKeyActor object`

        - `type: optional "admin_api_key_actor"`

          default: admin_api_key_actor

        - `admin_api_key_id: string`

        - `ip_address: string`

        - `user_agent: string`

      - `ServiceAccountActor object`

        - `type: optional "service_account_actor"`

          default: service_account_actor

        - `ip_address: string`

        - `service_account_id: string`

        - `user_agent: string`

      - `ScimDirectorySyncActor object`

        - `type: optional "scim_directory_sync_actor"`

          default: scim_directory_sync_actor

        - `directory_id: string`

        - `workos_event_id: string`

        - `idp_connection_type: optional string or null`

      - `FederatedIdentityActor object`

        A federated external workload authenticated via a verified OIDC token.

        Carries the verified issuer, subject, and audience claims from the
        presented JWT.

        - `type: optional "federated_identity_actor"`

          default: federated_identity_actor

        - `issuer: string`

        - `subject: string`

        - `audience: optional array of string`

        - `ip_address: optional string or null`

        - `user_agent: optional string or null`

      - `FederatedActor object`

        An external identity asserted by a trusted provider — a cloud-provider
        gateway or a customer-registered federation issuer — acting without an
        Anthropic-provisioned account or service account.

        - `type: optional "federated_actor"`

          default: federated_actor

        - `provider: Aws or Azure or Gcp or Oidc`

          - `Aws object`

            Asserting party: the AWS account the organization is bound to.

            - `type: optional "aws"`

              default: aws

            - `account_id: string`

            - `signed_principal: string`

              The AWS-signed ARN of the IAM principal that requested the token.

          - `Azure object`

            Asserting party: the Azure subscription the organization is bound to.

            - `type: optional "azure"`

              default: azure

            - `subscription_id: string`

          - `Gcp object`

            Asserting party: the GCP project the organization is bound to.

            - `type: optional "gcp"`

              default: gcp

            - `project_number: string`

          - `Oidc object`

            Asserting party: a customer-registered OIDC federation issuer.

            - `type: optional "oidc"`

              default: oidc

            - `issuer: optional string or null`

              The federation issuer's URL. Null when the presented credential failed verification.

        - `ip_address: optional string or null`

        - `subject: optional string or null`

          The provider's verified identifier for the caller; its form depends on the provider.

        - `user_agent: optional string or null`

      - `AttestedDeviceActor object`

        An attested mobile device authenticated via Apple App Attest.

        - `type: optional "attested_device_actor"`

          default: attested_device_actor

        - `external_client_id: string`

        - `kid_hash: string`

        - `ip_address: optional string or null`

        - `user_agent: optional string or null`

    - `id: optional string`

      Unique identifier for the activity e.g. 'activity_abcd1234'

    - `created_at: optional string`

      When this activity occurred.

      format: date-time

    - `organization_id: optional string or null`

      Organization ID this activity is associated with

    - `organization_uuid: optional string or null`

      Organization UUID where the activity occurred. Null when the activity is not tied to an organization (for example, login and logout events or calls to the Compliance API).

  - `OrgDomainAddInitiated object`

    Organization domain verification was initiated.

    - `type: optional "org_domain_add_initiated"`

      default: org_domain_add_initiated

    - `actor: APIActor or UserActor or UnauthenticatedUserActor or 9 more`

      - `APIActor object`

        - `type: optional "api_actor"`

          default: api_actor

        - `api_key_id: string`

        - `ip_address: string`

        - `user_agent: string`

      - `UserActor object`

        - `type: optional "user_actor"`

          default: user_actor

        - `email_address: string`

          format: email

        - `ip_address: string`

        - `user_agent: string`

        - `user_id: string`

      - `UnauthenticatedUserActor object`

        - `type: optional "unauthenticated_user_actor"`

          default: unauthenticated_user_actor

        - `ip_address: string`

        - `user_agent: string`

        - `unauthenticated_email_address: optional string or null`

          format: email

      - `AnthropicActor object`

        - `type: optional "anthropic_actor"`

          default: anthropic_actor

        - `email_address: optional string or null`

          format: email

      - `SystemActor object`

        Automated background processing performed by Anthropic systems, acting
        without a user or customer credential.

        - `type: optional "system_actor"`

          default: system_actor

        - `service: optional string or null`

          Name of the automated process that performed the action, when known.

      - `AgentActor object`

        An agent acting under its own identity rather than a user's.

        - `type: optional "agent_actor"`

          default: agent_actor

        - `agent_id: string`

          The agent's ID, such as "cagt_01HX...".

      - `AdminAPIKeyActor object`

        - `type: optional "admin_api_key_actor"`

          default: admin_api_key_actor

        - `admin_api_key_id: string`

        - `ip_address: string`

        - `user_agent: string`

      - `ServiceAccountActor object`

        - `type: optional "service_account_actor"`

          default: service_account_actor

        - `ip_address: string`

        - `service_account_id: string`

        - `user_agent: string`

      - `ScimDirectorySyncActor object`

        - `type: optional "scim_directory_sync_actor"`

          default: scim_directory_sync_actor

        - `directory_id: string`

        - `workos_event_id: string`

        - `idp_connection_type: optional string or null`

      - `FederatedIdentityActor object`

        A federated external workload authenticated via a verified OIDC token.

        Carries the verified issuer, subject, and audience claims from the
        presented JWT.

        - `type: optional "federated_identity_actor"`

          default: federated_identity_actor

        - `issuer: string`

        - `subject: string`

        - `audience: optional array of string`

        - `ip_address: optional string or null`

        - `user_agent: optional string or null`

      - `FederatedActor object`

        An external identity asserted by a trusted provider — a cloud-provider
        gateway or a customer-registered federation issuer — acting without an
        Anthropic-provisioned account or service account.

        - `type: optional "federated_actor"`

          default: federated_actor

        - `provider: Aws or Azure or Gcp or Oidc`

          - `Aws object`

            Asserting party: the AWS account the organization is bound to.

            - `type: optional "aws"`

              default: aws

            - `account_id: string`

            - `signed_principal: string`

              The AWS-signed ARN of the IAM principal that requested the token.

          - `Azure object`

            Asserting party: the Azure subscription the organization is bound to.

            - `type: optional "azure"`

              default: azure

            - `subscription_id: string`

          - `Gcp object`

            Asserting party: the GCP project the organization is bound to.

            - `type: optional "gcp"`

              default: gcp

            - `project_number: string`

          - `Oidc object`

            Asserting party: a customer-registered OIDC federation issuer.

            - `type: optional "oidc"`

              default: oidc

            - `issuer: optional string or null`

              The federation issuer's URL. Null when the presented credential failed verification.

        - `ip_address: optional string or null`

        - `subject: optional string or null`

          The provider's verified identifier for the caller; its form depends on the provider.

        - `user_agent: optional string or null`

      - `AttestedDeviceActor object`

        An attested mobile device authenticated via Apple App Attest.

        - `type: optional "attested_device_actor"`

          default: attested_device_actor

        - `external_client_id: string`

        - `kid_hash: string`

        - `ip_address: optional string or null`

        - `user_agent: optional string or null`

    - `id: optional string`

      Unique identifier for the activity e.g. 'activity_abcd1234'

    - `created_at: optional string`

      When this activity occurred.

      format: date-time

    - `organization_id: optional string or null`

      Organization ID this activity is associated with

    - `organization_uuid: optional string or null`

      Organization UUID where the activity occurred. Null when the activity is not tied to an organization (for example, login and logout events or calls to the Compliance API).

  - `OrgDomainRemoved object`

    Organization domain was removed.

    - `type: optional "org_domain_removed"`

      default: org_domain_removed

    - `actor: APIActor or UserActor or UnauthenticatedUserActor or 9 more`

      - `APIActor object`

        - `type: optional "api_actor"`

          default: api_actor

        - `api_key_id: string`

        - `ip_address: string`

        - `user_agent: string`

      - `UserActor object`

        - `type: optional "user_actor"`

          default: user_actor

        - `email_address: string`

          format: email

        - `ip_address: string`

        - `user_agent: string`

        - `user_id: string`

      - `UnauthenticatedUserActor object`

        - `type: optional "unauthenticated_user_actor"`

          default: unauthenticated_user_actor

        - `ip_address: string`

        - `user_agent: string`

        - `unauthenticated_email_address: optional string or null`

          format: email

      - `AnthropicActor object`

        - `type: optional "anthropic_actor"`

          default: anthropic_actor

        - `email_address: optional string or null`

          format: email

      - `SystemActor object`

        Automated background processing performed by Anthropic systems, acting
        without a user or customer credential.

        - `type: optional "system_actor"`

          default: system_actor

        - `service: optional string or null`

          Name of the automated process that performed the action, when known.

      - `AgentActor object`

        An agent acting under its own identity rather than a user's.

        - `type: optional "agent_actor"`

          default: agent_actor

        - `agent_id: string`

          The agent's ID, such as "cagt_01HX...".

      - `AdminAPIKeyActor object`

        - `type: optional "admin_api_key_actor"`

          default: admin_api_key_actor

        - `admin_api_key_id: string`

        - `ip_address: string`

        - `user_agent: string`

      - `ServiceAccountActor object`

        - `type: optional "service_account_actor"`

          default: service_account_actor

        - `ip_address: string`

        - `service_account_id: string`

        - `user_agent: string`

      - `ScimDirectorySyncActor object`

        - `type: optional "scim_directory_sync_actor"`

          default: scim_directory_sync_actor

        - `directory_id: string`

        - `workos_event_id: string`

        - `idp_connection_type: optional string or null`

      - `FederatedIdentityActor object`

        A federated external workload authenticated via a verified OIDC token.

        Carries the verified issuer, subject, and audience claims from the
        presented JWT.

        - `type: optional "federated_identity_actor"`

          default: federated_identity_actor

        - `issuer: string`

        - `subject: string`

        - `audience: optional array of string`

        - `ip_address: optional string or null`

        - `user_agent: optional string or null`

      - `FederatedActor object`

        An external identity asserted by a trusted provider — a cloud-provider
        gateway or a customer-registered federation issuer — acting without an
        Anthropic-provisioned account or service account.

        - `type: optional "federated_actor"`

          default: federated_actor

        - `provider: Aws or Azure or Gcp or Oidc`

          - `Aws object`

            Asserting party: the AWS account the organization is bound to.

            - `type: optional "aws"`

              default: aws

            - `account_id: string`

            - `signed_principal: string`

              The AWS-signed ARN of the IAM principal that requested the token.

          - `Azure object`

            Asserting party: the Azure subscription the organization is bound to.

            - `type: optional "azure"`

              default: azure

            - `subscription_id: string`

          - `Gcp object`

            Asserting party: the GCP project the organization is bound to.

            - `type: optional "gcp"`

              default: gcp

            - `project_number: string`

          - `Oidc object`

            Asserting party: a customer-registered OIDC federation issuer.

            - `type: optional "oidc"`

              default: oidc

            - `issuer: optional string or null`

              The federation issuer's URL. Null when the presented credential failed verification.

        - `ip_address: optional string or null`

        - `subject: optional string or null`

          The provider's verified identifier for the caller; its form depends on the provider.

        - `user_agent: optional string or null`

      - `AttestedDeviceActor object`

        An attested mobile device authenticated via Apple App Attest.

        - `type: optional "attested_device_actor"`

          default: attested_device_actor

        - `external_client_id: string`

        - `kid_hash: string`

        - `ip_address: optional string or null`

        - `user_agent: optional string or null`

    - `id: optional string`

      Unique identifier for the activity e.g. 'activity_abcd1234'

    - `created_at: optional string`

      When this activity occurred.

      format: date-time

    - `domain: optional string or null`

      The email domain that was removed from the organization, e.g. "example.com".

    - `organization_id: optional string or null`

      Organization ID this activity is associated with

    - `organization_uuid: optional string or null`

      Organization UUID where the activity occurred. Null when the activity is not tied to an organization (for example, login and logout events or calls to the Compliance API).

  - `OrgDomainSSOEnforcementUpdated object`

    A verified domain's single sign-on requirement changed, per surface.

    - `type: optional "org_domain_sso_enforcement_updated"`

      default: org_domain_sso_enforcement_updated

    - `actor: APIActor or UserActor or UnauthenticatedUserActor or 9 more`

      - `APIActor object`

        - `type: optional "api_actor"`

          default: api_actor

        - `api_key_id: string`

        - `ip_address: string`

        - `user_agent: string`

      - `UserActor object`

        - `type: optional "user_actor"`

          default: user_actor

        - `email_address: string`

          format: email

        - `ip_address: string`

        - `user_agent: string`

        - `user_id: string`

      - `UnauthenticatedUserActor object`

        - `type: optional "unauthenticated_user_actor"`

          default: unauthenticated_user_actor

        - `ip_address: string`

        - `user_agent: string`

        - `unauthenticated_email_address: optional string or null`

          format: email

      - `AnthropicActor object`

        - `type: optional "anthropic_actor"`

          default: anthropic_actor

        - `email_address: optional string or null`

          format: email

      - `SystemActor object`

        Automated background processing performed by Anthropic systems, acting
        without a user or customer credential.

        - `type: optional "system_actor"`

          default: system_actor

        - `service: optional string or null`

          Name of the automated process that performed the action, when known.

      - `AgentActor object`

        An agent acting under its own identity rather than a user's.

        - `type: optional "agent_actor"`

          default: agent_actor

        - `agent_id: string`

          The agent's ID, such as "cagt_01HX...".

      - `AdminAPIKeyActor object`

        - `type: optional "admin_api_key_actor"`

          default: admin_api_key_actor

        - `admin_api_key_id: string`

        - `ip_address: string`

        - `user_agent: string`

      - `ServiceAccountActor object`

        - `type: optional "service_account_actor"`

          default: service_account_actor

        - `ip_address: string`

        - `service_account_id: string`

        - `user_agent: string`

      - `ScimDirectorySyncActor object`

        - `type: optional "scim_directory_sync_actor"`

          default: scim_directory_sync_actor

        - `directory_id: string`

        - `workos_event_id: string`

        - `idp_connection_type: optional string or null`

      - `FederatedIdentityActor object`

        A federated external workload authenticated via a verified OIDC token.

        Carries the verified issuer, subject, and audience claims from the
        presented JWT.

        - `type: optional "federated_identity_actor"`

          default: federated_identity_actor

        - `issuer: string`

        - `subject: string`

        - `audience: optional array of string`

        - `ip_address: optional string or null`

        - `user_agent: optional string or null`

      - `FederatedActor object`

        An external identity asserted by a trusted provider — a cloud-provider
        gateway or a customer-registered federation issuer — acting without an
        Anthropic-provisioned account or service account.

        - `type: optional "federated_actor"`

          default: federated_actor

        - `provider: Aws or Azure or Gcp or Oidc`

          - `Aws object`

            Asserting party: the AWS account the organization is bound to.

            - `type: optional "aws"`

              default: aws

            - `account_id: string`

            - `signed_principal: string`

              The AWS-signed ARN of the IAM principal that requested the token.

          - `Azure object`

            Asserting party: the Azure subscription the organization is bound to.

            - `type: optional "azure"`

              default: azure

            - `subscription_id: string`

          - `Gcp object`

            Asserting party: the GCP project the organization is bound to.

            - `type: optional "gcp"`

              default: gcp

            - `project_number: string`

          - `Oidc object`

            Asserting party: a customer-registered OIDC federation issuer.

            - `type: optional "oidc"`

              default: oidc

            - `issuer: optional string or null`

              The federation issuer's URL. Null when the presented credential failed verification.

        - `ip_address: optional string or null`

        - `subject: optional string or null`

          The provider's verified identifier for the caller; its form depends on the provider.

        - `user_agent: optional string or null`

      - `AttestedDeviceActor object`

        An attested mobile device authenticated via Apple App Attest.

        - `type: optional "attested_device_actor"`

          default: attested_device_actor

        - `external_client_id: string`

        - `kid_hash: string`

        - `ip_address: optional string or null`

        - `user_agent: optional string or null`

    - `claudeai_sso_enforced: boolean`

      Whether single sign-on is required on claude.ai after the change.

    - `console_sso_enforced: boolean`

      Whether single sign-on is required on the Console after the change.

    - `domain: string`

      The verified domain whose requirement changed.

    - `previous_claudeai_sso_enforced: boolean`

      Whether single sign-on was required on claude.ai before the change.

    - `previous_console_sso_enforced: boolean`

      Whether single sign-on was required on the Console before the change.

    - `id: optional string`

      Unique identifier for the activity e.g. 'activity_abcd1234'

    - `created_at: optional string`

      When this activity occurred.

      format: date-time

    - `idp_connection_ids: optional array of string`

      The identity provider connections (e.g. "idpc_01Ab...") the domain routes to at the time of the change, in the order they were added to the domain. Empty if it routes to none.

    - `organization_id: optional string or null`

      Organization ID this activity is associated with

    - `organization_uuid: optional string or null`

      Organization UUID where the activity occurred. Null when the activity is not tied to an organization (for example, login and logout events or calls to the Compliance API).

  - `OrgDomainSSORoutingUpdated object`

    A verified domain's single sign-on routing was saved or changed. Lists the identity provider connections the domain's users sign in through before and after; the two lists are the same when a save changed nothing.

    - `type: optional "org_domain_sso_routing_updated"`

      default: org_domain_sso_routing_updated

    - `actor: APIActor or UserActor or UnauthenticatedUserActor or 9 more`

      - `APIActor object`

        - `type: optional "api_actor"`

          default: api_actor

        - `api_key_id: string`

        - `ip_address: string`

        - `user_agent: string`

      - `UserActor object`

        - `type: optional "user_actor"`

          default: user_actor

        - `email_address: string`

          format: email

        - `ip_address: string`

        - `user_agent: string`

        - `user_id: string`

      - `UnauthenticatedUserActor object`

        - `type: optional "unauthenticated_user_actor"`

          default: unauthenticated_user_actor

        - `ip_address: string`

        - `user_agent: string`

        - `unauthenticated_email_address: optional string or null`

          format: email

      - `AnthropicActor object`

        - `type: optional "anthropic_actor"`

          default: anthropic_actor

        - `email_address: optional string or null`

          format: email

      - `SystemActor object`

        Automated background processing performed by Anthropic systems, acting
        without a user or customer credential.

        - `type: optional "system_actor"`

          default: system_actor

        - `service: optional string or null`

          Name of the automated process that performed the action, when known.

      - `AgentActor object`

        An agent acting under its own identity rather than a user's.

        - `type: optional "agent_actor"`

          default: agent_actor

        - `agent_id: string`

          The agent's ID, such as "cagt_01HX...".

      - `AdminAPIKeyActor object`

        - `type: optional "admin_api_key_actor"`

          default: admin_api_key_actor

        - `admin_api_key_id: string`

        - `ip_address: string`

        - `user_agent: string`

      - `ServiceAccountActor object`

        - `type: optional "service_account_actor"`

          default: service_account_actor

        - `ip_address: string`

        - `service_account_id: string`

        - `user_agent: string`

      - `ScimDirectorySyncActor object`

        - `type: optional "scim_directory_sync_actor"`

          default: scim_directory_sync_actor

        - `directory_id: string`

        - `workos_event_id: string`

        - `idp_connection_type: optional string or null`

      - `FederatedIdentityActor object`

        A federated external workload authenticated via a verified OIDC token.

        Carries the verified issuer, subject, and audience claims from the
        presented JWT.

        - `type: optional "federated_identity_actor"`

          default: federated_identity_actor

        - `issuer: string`

        - `subject: string`

        - `audience: optional array of string`

        - `ip_address: optional string or null`

        - `user_agent: optional string or null`

      - `FederatedActor object`

        An external identity asserted by a trusted provider — a cloud-provider
        gateway or a customer-registered federation issuer — acting without an
        Anthropic-provisioned account or service account.

        - `type: optional "federated_actor"`

          default: federated_actor

        - `provider: Aws or Azure or Gcp or Oidc`

          - `Aws object`

            Asserting party: the AWS account the organization is bound to.

            - `type: optional "aws"`

              default: aws

            - `account_id: string`

            - `signed_principal: string`

              The AWS-signed ARN of the IAM principal that requested the token.

          - `Azure object`

            Asserting party: the Azure subscription the organization is bound to.

            - `type: optional "azure"`

              default: azure

            - `subscription_id: string`

          - `Gcp object`

            Asserting party: the GCP project the organization is bound to.

            - `type: optional "gcp"`

              default: gcp

            - `project_number: string`

          - `Oidc object`

            Asserting party: a customer-registered OIDC federation issuer.

            - `type: optional "oidc"`

              default: oidc

            - `issuer: optional string or null`

              The federation issuer's URL. Null when the presented credential failed verification.

        - `ip_address: optional string or null`

        - `subject: optional string or null`

          The provider's verified identifier for the caller; its form depends on the provider.

        - `user_agent: optional string or null`

      - `AttestedDeviceActor object`

        An attested mobile device authenticated via Apple App Attest.

        - `type: optional "attested_device_actor"`

          default: attested_device_actor

        - `external_client_id: string`

        - `kid_hash: string`

        - `ip_address: optional string or null`

        - `user_agent: optional string or null`

    - `domain: string`

      The verified domain whose routing changed.

    - `id: optional string`

      Unique identifier for the activity e.g. 'activity_abcd1234'

    - `created_at: optional string`

      When this activity occurred.

      format: date-time

    - `idp_connection_ids: optional array of string`

      The identity provider connections (e.g. "idpc_01Ab...") the domain routes to after, in the order they were added to the domain. Empty if it routes to none.

    - `organization_id: optional string or null`

      Organization ID this activity is associated with

    - `organization_uuid: optional string or null`

      Organization UUID where the activity occurred. Null when the activity is not tied to an organization (for example, login and logout events or calls to the Compliance API).

    - `previous_idp_connection_ids: optional array of string`

      The identity provider connections (e.g. "idpc_01Ab...") the domain routed to before, in the order they were added to the domain. Empty if it routed to none.

  - `OrgDomainVerified object`

    Organization domain was verified.

    - `type: optional "org_domain_verified"`

      default: org_domain_verified

    - `actor: APIActor or UserActor or UnauthenticatedUserActor or 9 more`

      - `APIActor object`

        - `type: optional "api_actor"`

          default: api_actor

        - `api_key_id: string`

        - `ip_address: string`

        - `user_agent: string`

      - `UserActor object`

        - `type: optional "user_actor"`

          default: user_actor

        - `email_address: string`

          format: email

        - `ip_address: string`

        - `user_agent: string`

        - `user_id: string`

      - `UnauthenticatedUserActor object`

        - `type: optional "unauthenticated_user_actor"`

          default: unauthenticated_user_actor

        - `ip_address: string`

        - `user_agent: string`

        - `unauthenticated_email_address: optional string or null`

          format: email

      - `AnthropicActor object`

        - `type: optional "anthropic_actor"`

          default: anthropic_actor

        - `email_address: optional string or null`

          format: email

      - `SystemActor object`

        Automated background processing performed by Anthropic systems, acting
        without a user or customer credential.

        - `type: optional "system_actor"`

          default: system_actor

        - `service: optional string or null`

          Name of the automated process that performed the action, when known.

      - `AgentActor object`

        An agent acting under its own identity rather than a user's.

        - `type: optional "agent_actor"`

          default: agent_actor

        - `agent_id: string`

          The agent's ID, such as "cagt_01HX...".

      - `AdminAPIKeyActor object`

        - `type: optional "admin_api_key_actor"`

          default: admin_api_key_actor

        - `admin_api_key_id: string`

        - `ip_address: string`

        - `user_agent: string`

      - `ServiceAccountActor object`

        - `type: optional "service_account_actor"`

          default: service_account_actor

        - `ip_address: string`

        - `service_account_id: string`

        - `user_agent: string`

      - `ScimDirectorySyncActor object`

        - `type: optional "scim_directory_sync_actor"`

          default: scim_directory_sync_actor

        - `directory_id: string`

        - `workos_event_id: string`

        - `idp_connection_type: optional string or null`

      - `FederatedIdentityActor object`

        A federated external workload authenticated via a verified OIDC token.

        Carries the verified issuer, subject, and audience claims from the
        presented JWT.

        - `type: optional "federated_identity_actor"`

          default: federated_identity_actor

        - `issuer: string`

        - `subject: string`

        - `audience: optional array of string`

        - `ip_address: optional string or null`

        - `user_agent: optional string or null`

      - `FederatedActor object`

        An external identity asserted by a trusted provider — a cloud-provider
        gateway or a customer-registered federation issuer — acting without an
        Anthropic-provisioned account or service account.

        - `type: optional "federated_actor"`

          default: federated_actor

        - `provider: Aws or Azure or Gcp or Oidc`

          - `Aws object`

            Asserting party: the AWS account the organization is bound to.

            - `type: optional "aws"`

              default: aws

            - `account_id: string`

            - `signed_principal: string`

              The AWS-signed ARN of the IAM principal that requested the token.

          - `Azure object`

            Asserting party: the Azure subscription the organization is bound to.

            - `type: optional "azure"`

              default: azure

            - `subscription_id: string`

          - `Gcp object`

            Asserting party: the GCP project the organization is bound to.

            - `type: optional "gcp"`

              default: gcp

            - `project_number: string`

          - `Oidc object`

            Asserting party: a customer-registered OIDC federation issuer.

            - `type: optional "oidc"`

              default: oidc

            - `issuer: optional string or null`

              The federation issuer's URL. Null when the presented credential failed verification.

        - `ip_address: optional string or null`

        - `subject: optional string or null`

          The provider's verified identifier for the caller; its form depends on the provider.

        - `user_agent: optional string or null`

      - `AttestedDeviceActor object`

        An attested mobile device authenticated via Apple App Attest.

        - `type: optional "attested_device_actor"`

          default: attested_device_actor

        - `external_client_id: string`

        - `kid_hash: string`

        - `ip_address: optional string or null`

        - `user_agent: optional string or null`

    - `id: optional string`

      Unique identifier for the activity e.g. 'activity_abcd1234'

    - `created_at: optional string`

      When this activity occurred.

      format: date-time

    - `domain: optional string or null`

      The email domain that was verified for the organization, e.g. "example.com".

    - `organization_id: optional string or null`

      Organization ID this activity is associated with

    - `organization_uuid: optional string or null`

      Organization UUID where the activity occurred. Null when the activity is not tied to an organization (for example, login and logout events or calls to the Compliance API).

  - `OrgEntraTenantLinked object`

    A Microsoft Entra tenant was linked to the organization.

    - `type: optional "org_entra_tenant_linked"`

      default: org_entra_tenant_linked

    - `actor: APIActor or UserActor or UnauthenticatedUserActor or 9 more`

      - `APIActor object`

        - `type: optional "api_actor"`

          default: api_actor

        - `api_key_id: string`

        - `ip_address: string`

        - `user_agent: string`

      - `UserActor object`

        - `type: optional "user_actor"`

          default: user_actor

        - `email_address: string`

          format: email

        - `ip_address: string`

        - `user_agent: string`

        - `user_id: string`

      - `UnauthenticatedUserActor object`

        - `type: optional "unauthenticated_user_actor"`

          default: unauthenticated_user_actor

        - `ip_address: string`

        - `user_agent: string`

        - `unauthenticated_email_address: optional string or null`

          format: email

      - `AnthropicActor object`

        - `type: optional "anthropic_actor"`

          default: anthropic_actor

        - `email_address: optional string or null`

          format: email

      - `SystemActor object`

        Automated background processing performed by Anthropic systems, acting
        without a user or customer credential.

        - `type: optional "system_actor"`

          default: system_actor

        - `service: optional string or null`

          Name of the automated process that performed the action, when known.

      - `AgentActor object`

        An agent acting under its own identity rather than a user's.

        - `type: optional "agent_actor"`

          default: agent_actor

        - `agent_id: string`

          The agent's ID, such as "cagt_01HX...".

      - `AdminAPIKeyActor object`

        - `type: optional "admin_api_key_actor"`

          default: admin_api_key_actor

        - `admin_api_key_id: string`

        - `ip_address: string`

        - `user_agent: string`

      - `ServiceAccountActor object`

        - `type: optional "service_account_actor"`

          default: service_account_actor

        - `ip_address: string`

        - `service_account_id: string`

        - `user_agent: string`

      - `ScimDirectorySyncActor object`

        - `type: optional "scim_directory_sync_actor"`

          default: scim_directory_sync_actor

        - `directory_id: string`

        - `workos_event_id: string`

        - `idp_connection_type: optional string or null`

      - `FederatedIdentityActor object`

        A federated external workload authenticated via a verified OIDC token.

        Carries the verified issuer, subject, and audience claims from the
        presented JWT.

        - `type: optional "federated_identity_actor"`

          default: federated_identity_actor

        - `issuer: string`

        - `subject: string`

        - `audience: optional array of string`

        - `ip_address: optional string or null`

        - `user_agent: optional string or null`

      - `FederatedActor object`

        An external identity asserted by a trusted provider — a cloud-provider
        gateway or a customer-registered federation issuer — acting without an
        Anthropic-provisioned account or service account.

        - `type: optional "federated_actor"`

          default: federated_actor

        - `provider: Aws or Azure or Gcp or Oidc`

          - `Aws object`

            Asserting party: the AWS account the organization is bound to.

            - `type: optional "aws"`

              default: aws

            - `account_id: string`

            - `signed_principal: string`

              The AWS-signed ARN of the IAM principal that requested the token.

          - `Azure object`

            Asserting party: the Azure subscription the organization is bound to.

            - `type: optional "azure"`

              default: azure

            - `subscription_id: string`

          - `Gcp object`

            Asserting party: the GCP project the organization is bound to.

            - `type: optional "gcp"`

              default: gcp

            - `project_number: string`

          - `Oidc object`

            Asserting party: a customer-registered OIDC federation issuer.

            - `type: optional "oidc"`

              default: oidc

            - `issuer: optional string or null`

              The federation issuer's URL. Null when the presented credential failed verification.

        - `ip_address: optional string or null`

        - `subject: optional string or null`

          The provider's verified identifier for the caller; its form depends on the provider.

        - `user_agent: optional string or null`

      - `AttestedDeviceActor object`

        An attested mobile device authenticated via Apple App Attest.

        - `type: optional "attested_device_actor"`

          default: attested_device_actor

        - `external_client_id: string`

        - `kid_hash: string`

        - `ip_address: optional string or null`

        - `user_agent: optional string or null`

    - `entra_tenant_id: string`

      Directory (tenant) ID of the Microsoft Entra tenant that was linked.

    - `id: optional string`

      Unique identifier for the activity e.g. 'activity_abcd1234'

    - `created_at: optional string`

      When this activity occurred.

      format: date-time

    - `organization_id: optional string or null`

      Organization ID this activity is associated with

    - `organization_uuid: optional string or null`

      Organization UUID where the activity occurred. Null when the activity is not tied to an organization (for example, login and logout events or calls to the Compliance API).

  - `OrgEntraTenantUnlinked object`

    A Microsoft Entra tenant was unlinked from the organization.

    - `type: optional "org_entra_tenant_unlinked"`

      default: org_entra_tenant_unlinked

    - `actor: APIActor or UserActor or UnauthenticatedUserActor or 9 more`

      - `APIActor object`

        - `type: optional "api_actor"`

          default: api_actor

        - `api_key_id: string`

        - `ip_address: string`

        - `user_agent: string`

      - `UserActor object`

        - `type: optional "user_actor"`

          default: user_actor

        - `email_address: string`

          format: email

        - `ip_address: string`

        - `user_agent: string`

        - `user_id: string`

      - `UnauthenticatedUserActor object`

        - `type: optional "unauthenticated_user_actor"`

          default: unauthenticated_user_actor

        - `ip_address: string`

        - `user_agent: string`

        - `unauthenticated_email_address: optional string or null`

          format: email

      - `AnthropicActor object`

        - `type: optional "anthropic_actor"`

          default: anthropic_actor

        - `email_address: optional string or null`

          format: email

      - `SystemActor object`

        Automated background processing performed by Anthropic systems, acting
        without a user or customer credential.

        - `type: optional "system_actor"`

          default: system_actor

        - `service: optional string or null`

          Name of the automated process that performed the action, when known.

      - `AgentActor object`

        An agent acting under its own identity rather than a user's.

        - `type: optional "agent_actor"`

          default: agent_actor

        - `agent_id: string`

          The agent's ID, such as "cagt_01HX...".

      - `AdminAPIKeyActor object`

        - `type: optional "admin_api_key_actor"`

          default: admin_api_key_actor

        - `admin_api_key_id: string`

        - `ip_address: string`

        - `user_agent: string`

      - `ServiceAccountActor object`

        - `type: optional "service_account_actor"`

          default: service_account_actor

        - `ip_address: string`

        - `service_account_id: string`

        - `user_agent: string`

      - `ScimDirectorySyncActor object`

        - `type: optional "scim_directory_sync_actor"`

          default: scim_directory_sync_actor

        - `directory_id: string`

        - `workos_event_id: string`

        - `idp_connection_type: optional string or null`

      - `FederatedIdentityActor object`

        A federated external workload authenticated via a verified OIDC token.

        Carries the verified issuer, subject, and audience claims from the
        presented JWT.

        - `type: optional "federated_identity_actor"`

          default: federated_identity_actor

        - `issuer: string`

        - `subject: string`

        - `audience: optional array of string`

        - `ip_address: optional string or null`

        - `user_agent: optional string or null`

      - `FederatedActor object`

        An external identity asserted by a trusted provider — a cloud-provider
        gateway or a customer-registered federation issuer — acting without an
        Anthropic-provisioned account or service account.

        - `type: optional "federated_actor"`

          default: federated_actor

        - `provider: Aws or Azure or Gcp or Oidc`

          - `Aws object`

            Asserting party: the AWS account the organization is bound to.

            - `type: optional "aws"`

              default: aws

            - `account_id: string`

            - `signed_principal: string`

              The AWS-signed ARN of the IAM principal that requested the token.

          - `Azure object`

            Asserting party: the Azure subscription the organization is bound to.

            - `type: optional "azure"`

              default: azure

            - `subscription_id: string`

          - `Gcp object`

            Asserting party: the GCP project the organization is bound to.

            - `type: optional "gcp"`

              default: gcp

            - `project_number: string`

          - `Oidc object`

            Asserting party: a customer-registered OIDC federation issuer.

            - `type: optional "oidc"`

              default: oidc

            - `issuer: optional string or null`

              The federation issuer's URL. Null when the presented credential failed verification.

        - `ip_address: optional string or null`

        - `subject: optional string or null`

          The provider's verified identifier for the caller; its form depends on the provider.

        - `user_agent: optional string or null`

      - `AttestedDeviceActor object`

        An attested mobile device authenticated via Apple App Attest.

        - `type: optional "attested_device_actor"`

          default: attested_device_actor

        - `external_client_id: string`

        - `kid_hash: string`

        - `ip_address: optional string or null`

        - `user_agent: optional string or null`

    - `entra_tenant_id: string`

      Directory (tenant) ID of the Microsoft Entra tenant that was unlinked.

    - `id: optional string`

      Unique identifier for the activity e.g. 'activity_abcd1234'

    - `created_at: optional string`

      When this activity occurred.

      format: date-time

    - `organization_id: optional string or null`

      Organization ID this activity is associated with

    - `organization_uuid: optional string or null`

      Organization UUID where the activity occurred. Null when the activity is not tied to an organization (for example, login and logout events or calls to the Compliance API).

  - `OrgExternalKeyCreated object`

    A CMEK external key config was created.

    - `type: optional "org_external_key_created"`

      default: org_external_key_created

    - `actor: APIActor or UserActor or UnauthenticatedUserActor or 9 more`

      - `APIActor object`

        - `type: optional "api_actor"`

          default: api_actor

        - `api_key_id: string`

        - `ip_address: string`

        - `user_agent: string`

      - `UserActor object`

        - `type: optional "user_actor"`

          default: user_actor

        - `email_address: string`

          format: email

        - `ip_address: string`

        - `user_agent: string`

        - `user_id: string`

      - `UnauthenticatedUserActor object`

        - `type: optional "unauthenticated_user_actor"`

          default: unauthenticated_user_actor

        - `ip_address: string`

        - `user_agent: string`

        - `unauthenticated_email_address: optional string or null`

          format: email

      - `AnthropicActor object`

        - `type: optional "anthropic_actor"`

          default: anthropic_actor

        - `email_address: optional string or null`

          format: email

      - `SystemActor object`

        Automated background processing performed by Anthropic systems, acting
        without a user or customer credential.

        - `type: optional "system_actor"`

          default: system_actor

        - `service: optional string or null`

          Name of the automated process that performed the action, when known.

      - `AgentActor object`

        An agent acting under its own identity rather than a user's.

        - `type: optional "agent_actor"`

          default: agent_actor

        - `agent_id: string`

          The agent's ID, such as "cagt_01HX...".

      - `AdminAPIKeyActor object`

        - `type: optional "admin_api_key_actor"`

          default: admin_api_key_actor

        - `admin_api_key_id: string`

        - `ip_address: string`

        - `user_agent: string`

      - `ServiceAccountActor object`

        - `type: optional "service_account_actor"`

          default: service_account_actor

        - `ip_address: string`

        - `service_account_id: string`

        - `user_agent: string`

      - `ScimDirectorySyncActor object`

        - `type: optional "scim_directory_sync_actor"`

          default: scim_directory_sync_actor

        - `directory_id: string`

        - `workos_event_id: string`

        - `idp_connection_type: optional string or null`

      - `FederatedIdentityActor object`

        A federated external workload authenticated via a verified OIDC token.

        Carries the verified issuer, subject, and audience claims from the
        presented JWT.

        - `type: optional "federated_identity_actor"`

          default: federated_identity_actor

        - `issuer: string`

        - `subject: string`

        - `audience: optional array of string`

        - `ip_address: optional string or null`

        - `user_agent: optional string or null`

      - `FederatedActor object`

        An external identity asserted by a trusted provider — a cloud-provider
        gateway or a customer-registered federation issuer — acting without an
        Anthropic-provisioned account or service account.

        - `type: optional "federated_actor"`

          default: federated_actor

        - `provider: Aws or Azure or Gcp or Oidc`

          - `Aws object`

            Asserting party: the AWS account the organization is bound to.

            - `type: optional "aws"`

              default: aws

            - `account_id: string`

            - `signed_principal: string`

              The AWS-signed ARN of the IAM principal that requested the token.

          - `Azure object`

            Asserting party: the Azure subscription the organization is bound to.

            - `type: optional "azure"`

              default: azure

            - `subscription_id: string`

          - `Gcp object`

            Asserting party: the GCP project the organization is bound to.

            - `type: optional "gcp"`

              default: gcp

            - `project_number: string`

          - `Oidc object`

            Asserting party: a customer-registered OIDC federation issuer.

            - `type: optional "oidc"`

              default: oidc

            - `issuer: optional string or null`

              The federation issuer's URL. Null when the presented credential failed verification.

        - `ip_address: optional string or null`

        - `subject: optional string or null`

          The provider's verified identifier for the caller; its form depends on the provider.

        - `user_agent: optional string or null`

      - `AttestedDeviceActor object`

        An attested mobile device authenticated via Apple App Attest.

        - `type: optional "attested_device_actor"`

          default: attested_device_actor

        - `external_client_id: string`

        - `kid_hash: string`

        - `ip_address: optional string or null`

        - `user_agent: optional string or null`

    - `external_key_id: string`

      Tagged ID of the created external key config

    - `provider: "aws" or "azure" or "gcp" or "unspecified"`

      KMS provider backing the key

      - `"aws"`

      - `"azure"`

      - `"gcp"`

      - `"unspecified"`

    - `id: optional string`

      Unique identifier for the activity e.g. 'activity_abcd1234'

    - `created_at: optional string`

      When this activity occurred.

      format: date-time

    - `organization_id: optional string or null`

      Organization ID this activity is associated with

    - `organization_uuid: optional string or null`

      Organization UUID where the activity occurred. Null when the activity is not tied to an organization (for example, login and logout events or calls to the Compliance API).

    - `user_profile_id: optional string or null`

      Tagged ID of the user profile the key is bound to; null when it is not bound to one

  - `OrgExternalKeyDeleted object`

    A CMEK external key config was deleted.

    - `type: optional "org_external_key_deleted"`

      default: org_external_key_deleted

    - `actor: APIActor or UserActor or UnauthenticatedUserActor or 9 more`

      - `APIActor object`

        - `type: optional "api_actor"`

          default: api_actor

        - `api_key_id: string`

        - `ip_address: string`

        - `user_agent: string`

      - `UserActor object`

        - `type: optional "user_actor"`

          default: user_actor

        - `email_address: string`

          format: email

        - `ip_address: string`

        - `user_agent: string`

        - `user_id: string`

      - `UnauthenticatedUserActor object`

        - `type: optional "unauthenticated_user_actor"`

          default: unauthenticated_user_actor

        - `ip_address: string`

        - `user_agent: string`

        - `unauthenticated_email_address: optional string or null`

          format: email

      - `AnthropicActor object`

        - `type: optional "anthropic_actor"`

          default: anthropic_actor

        - `email_address: optional string or null`

          format: email

      - `SystemActor object`

        Automated background processing performed by Anthropic systems, acting
        without a user or customer credential.

        - `type: optional "system_actor"`

          default: system_actor

        - `service: optional string or null`

          Name of the automated process that performed the action, when known.

      - `AgentActor object`

        An agent acting under its own identity rather than a user's.

        - `type: optional "agent_actor"`

          default: agent_actor

        - `agent_id: string`

          The agent's ID, such as "cagt_01HX...".

      - `AdminAPIKeyActor object`

        - `type: optional "admin_api_key_actor"`

          default: admin_api_key_actor

        - `admin_api_key_id: string`

        - `ip_address: string`

        - `user_agent: string`

      - `ServiceAccountActor object`

        - `type: optional "service_account_actor"`

          default: service_account_actor

        - `ip_address: string`

        - `service_account_id: string`

        - `user_agent: string`

      - `ScimDirectorySyncActor object`

        - `type: optional "scim_directory_sync_actor"`

          default: scim_directory_sync_actor

        - `directory_id: string`

        - `workos_event_id: string`

        - `idp_connection_type: optional string or null`

      - `FederatedIdentityActor object`

        A federated external workload authenticated via a verified OIDC token.

        Carries the verified issuer, subject, and audience claims from the
        presented JWT.

        - `type: optional "federated_identity_actor"`

          default: federated_identity_actor

        - `issuer: string`

        - `subject: string`

        - `audience: optional array of string`

        - `ip_address: optional string or null`

        - `user_agent: optional string or null`

      - `FederatedActor object`

        An external identity asserted by a trusted provider — a cloud-provider
        gateway or a customer-registered federation issuer — acting without an
        Anthropic-provisioned account or service account.

        - `type: optional "federated_actor"`

          default: federated_actor

        - `provider: Aws or Azure or Gcp or Oidc`

          - `Aws object`

            Asserting party: the AWS account the organization is bound to.

            - `type: optional "aws"`

              default: aws

            - `account_id: string`

            - `signed_principal: string`

              The AWS-signed ARN of the IAM principal that requested the token.

          - `Azure object`

            Asserting party: the Azure subscription the organization is bound to.

            - `type: optional "azure"`

              default: azure

            - `subscription_id: string`

          - `Gcp object`

            Asserting party: the GCP project the organization is bound to.

            - `type: optional "gcp"`

              default: gcp

            - `project_number: string`

          - `Oidc object`

            Asserting party: a customer-registered OIDC federation issuer.

            - `type: optional "oidc"`

              default: oidc

            - `issuer: optional string or null`

              The federation issuer's URL. Null when the presented credential failed verification.

        - `ip_address: optional string or null`

        - `subject: optional string or null`

          The provider's verified identifier for the caller; its form depends on the provider.

        - `user_agent: optional string or null`

      - `AttestedDeviceActor object`

        An attested mobile device authenticated via Apple App Attest.

        - `type: optional "attested_device_actor"`

          default: attested_device_actor

        - `external_client_id: string`

        - `kid_hash: string`

        - `ip_address: optional string or null`

        - `user_agent: optional string or null`

    - `external_key_id: string`

      Tagged ID of the deleted external key config

    - `id: optional string`

      Unique identifier for the activity e.g. 'activity_abcd1234'

    - `created_at: optional string`

      When this activity occurred.

      format: date-time

    - `organization_id: optional string or null`

      Organization ID this activity is associated with

    - `organization_uuid: optional string or null`

      Organization UUID where the activity occurred. Null when the activity is not tied to an organization (for example, login and logout events or calls to the Compliance API).

  - `OrgExternalKeyUpdated object`

    A CMEK external key config was updated.

    - `type: optional "org_external_key_updated"`

      default: org_external_key_updated

    - `actor: APIActor or UserActor or UnauthenticatedUserActor or 9 more`

      - `APIActor object`

        - `type: optional "api_actor"`

          default: api_actor

        - `api_key_id: string`

        - `ip_address: string`

        - `user_agent: string`

      - `UserActor object`

        - `type: optional "user_actor"`

          default: user_actor

        - `email_address: string`

          format: email

        - `ip_address: string`

        - `user_agent: string`

        - `user_id: string`

      - `UnauthenticatedUserActor object`

        - `type: optional "unauthenticated_user_actor"`

          default: unauthenticated_user_actor

        - `ip_address: string`

        - `user_agent: string`

        - `unauthenticated_email_address: optional string or null`

          format: email

      - `AnthropicActor object`

        - `type: optional "anthropic_actor"`

          default: anthropic_actor

        - `email_address: optional string or null`

          format: email

      - `SystemActor object`

        Automated background processing performed by Anthropic systems, acting
        without a user or customer credential.

        - `type: optional "system_actor"`

          default: system_actor

        - `service: optional string or null`

          Name of the automated process that performed the action, when known.

      - `AgentActor object`

        An agent acting under its own identity rather than a user's.

        - `type: optional "agent_actor"`

          default: agent_actor

        - `agent_id: string`

          The agent's ID, such as "cagt_01HX...".

      - `AdminAPIKeyActor object`

        - `type: optional "admin_api_key_actor"`

          default: admin_api_key_actor

        - `admin_api_key_id: string`

        - `ip_address: string`

        - `user_agent: string`

      - `ServiceAccountActor object`

        - `type: optional "service_account_actor"`

          default: service_account_actor

        - `ip_address: string`

        - `service_account_id: string`

        - `user_agent: string`

      - `ScimDirectorySyncActor object`

        - `type: optional "scim_directory_sync_actor"`

          default: scim_directory_sync_actor

        - `directory_id: string`

        - `workos_event_id: string`

        - `idp_connection_type: optional string or null`

      - `FederatedIdentityActor object`

        A federated external workload authenticated via a verified OIDC token.

        Carries the verified issuer, subject, and audience claims from the
        presented JWT.

        - `type: optional "federated_identity_actor"`

          default: federated_identity_actor

        - `issuer: string`

        - `subject: string`

        - `audience: optional array of string`

        - `ip_address: optional string or null`

        - `user_agent: optional string or null`

      - `FederatedActor object`

        An external identity asserted by a trusted provider — a cloud-provider
        gateway or a customer-registered federation issuer — acting without an
        Anthropic-provisioned account or service account.

        - `type: optional "federated_actor"`

          default: federated_actor

        - `provider: Aws or Azure or Gcp or Oidc`

          - `Aws object`

            Asserting party: the AWS account the organization is bound to.

            - `type: optional "aws"`

              default: aws

            - `account_id: string`

            - `signed_principal: string`

              The AWS-signed ARN of the IAM principal that requested the token.

          - `Azure object`

            Asserting party: the Azure subscription the organization is bound to.

            - `type: optional "azure"`

              default: azure

            - `subscription_id: string`

          - `Gcp object`

            Asserting party: the GCP project the organization is bound to.

            - `type: optional "gcp"`

              default: gcp

            - `project_number: string`

          - `Oidc object`

            Asserting party: a customer-registered OIDC federation issuer.

            - `type: optional "oidc"`

              default: oidc

            - `issuer: optional string or null`

              The federation issuer's URL. Null when the presented credential failed verification.

        - `ip_address: optional string or null`

        - `subject: optional string or null`

          The provider's verified identifier for the caller; its form depends on the provider.

        - `user_agent: optional string or null`

      - `AttestedDeviceActor object`

        An attested mobile device authenticated via Apple App Attest.

        - `type: optional "attested_device_actor"`

          default: attested_device_actor

        - `external_client_id: string`

        - `kid_hash: string`

        - `ip_address: optional string or null`

        - `user_agent: optional string or null`

    - `external_key_id: string`

      Tagged ID of the updated external key config

    - `id: optional string`

      Unique identifier for the activity e.g. 'activity_abcd1234'

    - `created_at: optional string`

      When this activity occurred.

      format: date-time

    - `organization_id: optional string or null`

      Organization ID this activity is associated with

    - `organization_uuid: optional string or null`

      Organization UUID where the activity occurred. Null when the activity is not tied to an organization (for example, login and logout events or calls to the Compliance API).

    - `updates: optional array of object`

      The field-level changes applied in this update

      - `type: "display_name" or "geo" or "provider_config" or "unspecified"`

        The external key config field that changed

        - `"display_name"`

        - `"geo"`

        - `"provider_config"`

        - `"unspecified"`

      - `current_value: string`

        Field value immediately after this change

      - `previous_value: string`

        Field value immediately before this change

  - `OrgExternalKeyValidated object`

    A CMEK external key config was validated against the customer's KMS.

    - `type: optional "org_external_key_validated"`

      default: org_external_key_validated

    - `actor: APIActor or UserActor or UnauthenticatedUserActor or 9 more`

      - `APIActor object`

        - `type: optional "api_actor"`

          default: api_actor

        - `api_key_id: string`

        - `ip_address: string`

        - `user_agent: string`

      - `UserActor object`

        - `type: optional "user_actor"`

          default: user_actor

        - `email_address: string`

          format: email

        - `ip_address: string`

        - `user_agent: string`

        - `user_id: string`

      - `UnauthenticatedUserActor object`

        - `type: optional "unauthenticated_user_actor"`

          default: unauthenticated_user_actor

        - `ip_address: string`

        - `user_agent: string`

        - `unauthenticated_email_address: optional string or null`

          format: email

      - `AnthropicActor object`

        - `type: optional "anthropic_actor"`

          default: anthropic_actor

        - `email_address: optional string or null`

          format: email

      - `SystemActor object`

        Automated background processing performed by Anthropic systems, acting
        without a user or customer credential.

        - `type: optional "system_actor"`

          default: system_actor

        - `service: optional string or null`

          Name of the automated process that performed the action, when known.

      - `AgentActor object`

        An agent acting under its own identity rather than a user's.

        - `type: optional "agent_actor"`

          default: agent_actor

        - `agent_id: string`

          The agent's ID, such as "cagt_01HX...".

      - `AdminAPIKeyActor object`

        - `type: optional "admin_api_key_actor"`

          default: admin_api_key_actor

        - `admin_api_key_id: string`

        - `ip_address: string`

        - `user_agent: string`

      - `ServiceAccountActor object`

        - `type: optional "service_account_actor"`

          default: service_account_actor

        - `ip_address: string`

        - `service_account_id: string`

        - `user_agent: string`

      - `ScimDirectorySyncActor object`

        - `type: optional "scim_directory_sync_actor"`

          default: scim_directory_sync_actor

        - `directory_id: string`

        - `workos_event_id: string`

        - `idp_connection_type: optional string or null`

      - `FederatedIdentityActor object`

        A federated external workload authenticated via a verified OIDC token.

        Carries the verified issuer, subject, and audience claims from the
        presented JWT.

        - `type: optional "federated_identity_actor"`

          default: federated_identity_actor

        - `issuer: string`

        - `subject: string`

        - `audience: optional array of string`

        - `ip_address: optional string or null`

        - `user_agent: optional string or null`

      - `FederatedActor object`

        An external identity asserted by a trusted provider — a cloud-provider
        gateway or a customer-registered federation issuer — acting without an
        Anthropic-provisioned account or service account.

        - `type: optional "federated_actor"`

          default: federated_actor

        - `provider: Aws or Azure or Gcp or Oidc`

          - `Aws object`

            Asserting party: the AWS account the organization is bound to.

            - `type: optional "aws"`

              default: aws

            - `account_id: string`

            - `signed_principal: string`

              The AWS-signed ARN of the IAM principal that requested the token.

          - `Azure object`

            Asserting party: the Azure subscription the organization is bound to.

            - `type: optional "azure"`

              default: azure

            - `subscription_id: string`

          - `Gcp object`

            Asserting party: the GCP project the organization is bound to.

            - `type: optional "gcp"`

              default: gcp

            - `project_number: string`

          - `Oidc object`

            Asserting party: a customer-registered OIDC federation issuer.

            - `type: optional "oidc"`

              default: oidc

            - `issuer: optional string or null`

              The federation issuer's URL. Null when the presented credential failed verification.

        - `ip_address: optional string or null`

        - `subject: optional string or null`

          The provider's verified identifier for the caller; its form depends on the provider.

        - `user_agent: optional string or null`

      - `AttestedDeviceActor object`

        An attested mobile device authenticated via Apple App Attest.

        - `type: optional "attested_device_actor"`

          default: attested_device_actor

        - `external_client_id: string`

        - `kid_hash: string`

        - `ip_address: optional string or null`

        - `user_agent: optional string or null`

    - `external_key_id: string`

      Tagged ID of the validated external key config

    - `validation_result: "failure" or "success" or "unspecified"`

      Outcome of the encrypt/decrypt roundtrip

      - `"failure"`

      - `"success"`

      - `"unspecified"`

    - `id: optional string`

      Unique identifier for the activity e.g. 'activity_abcd1234'

    - `created_at: optional string`

      When this activity occurred.

      format: date-time

    - `organization_id: optional string or null`

      Organization ID this activity is associated with

    - `organization_uuid: optional string or null`

      Organization UUID where the activity occurred. Null when the activity is not tied to an organization (for example, login and logout events or calls to the Compliance API).

  - `OrgExternalStorageActivated object`

    An organization activated its External Storage after the storage passed verification.

    - `type: optional "org_external_storage_activated"`

      default: org_external_storage_activated

    - `actor: APIActor or UserActor or UnauthenticatedUserActor or 9 more`

      - `APIActor object`

        - `type: optional "api_actor"`

          default: api_actor

        - `api_key_id: string`

        - `ip_address: string`

        - `user_agent: string`

      - `UserActor object`

        - `type: optional "user_actor"`

          default: user_actor

        - `email_address: string`

          format: email

        - `ip_address: string`

        - `user_agent: string`

        - `user_id: string`

      - `UnauthenticatedUserActor object`

        - `type: optional "unauthenticated_user_actor"`

          default: unauthenticated_user_actor

        - `ip_address: string`

        - `user_agent: string`

        - `unauthenticated_email_address: optional string or null`

          format: email

      - `AnthropicActor object`

        - `type: optional "anthropic_actor"`

          default: anthropic_actor

        - `email_address: optional string or null`

          format: email

      - `SystemActor object`

        Automated background processing performed by Anthropic systems, acting
        without a user or customer credential.

        - `type: optional "system_actor"`

          default: system_actor

        - `service: optional string or null`

          Name of the automated process that performed the action, when known.

      - `AgentActor object`

        An agent acting under its own identity rather than a user's.

        - `type: optional "agent_actor"`

          default: agent_actor

        - `agent_id: string`

          The agent's ID, such as "cagt_01HX...".

      - `AdminAPIKeyActor object`

        - `type: optional "admin_api_key_actor"`

          default: admin_api_key_actor

        - `admin_api_key_id: string`

        - `ip_address: string`

        - `user_agent: string`

      - `ServiceAccountActor object`

        - `type: optional "service_account_actor"`

          default: service_account_actor

        - `ip_address: string`

        - `service_account_id: string`

        - `user_agent: string`

      - `ScimDirectorySyncActor object`

        - `type: optional "scim_directory_sync_actor"`

          default: scim_directory_sync_actor

        - `directory_id: string`

        - `workos_event_id: string`

        - `idp_connection_type: optional string or null`

      - `FederatedIdentityActor object`

        A federated external workload authenticated via a verified OIDC token.

        Carries the verified issuer, subject, and audience claims from the
        presented JWT.

        - `type: optional "federated_identity_actor"`

          default: federated_identity_actor

        - `issuer: string`

        - `subject: string`

        - `audience: optional array of string`

        - `ip_address: optional string or null`

        - `user_agent: optional string or null`

      - `FederatedActor object`

        An external identity asserted by a trusted provider — a cloud-provider
        gateway or a customer-registered federation issuer — acting without an
        Anthropic-provisioned account or service account.

        - `type: optional "federated_actor"`

          default: federated_actor

        - `provider: Aws or Azure or Gcp or Oidc`

          - `Aws object`

            Asserting party: the AWS account the organization is bound to.

            - `type: optional "aws"`

              default: aws

            - `account_id: string`

            - `signed_principal: string`

              The AWS-signed ARN of the IAM principal that requested the token.

          - `Azure object`

            Asserting party: the Azure subscription the organization is bound to.

            - `type: optional "azure"`

              default: azure

            - `subscription_id: string`

          - `Gcp object`

            Asserting party: the GCP project the organization is bound to.

            - `type: optional "gcp"`

              default: gcp

            - `project_number: string`

          - `Oidc object`

            Asserting party: a customer-registered OIDC federation issuer.

            - `type: optional "oidc"`

              default: oidc

            - `issuer: optional string or null`

              The federation issuer's URL. Null when the presented credential failed verification.

        - `ip_address: optional string or null`

        - `subject: optional string or null`

          The provider's verified identifier for the caller; its form depends on the provider.

        - `user_agent: optional string or null`

      - `AttestedDeviceActor object`

        An attested mobile device authenticated via Apple App Attest.

        - `type: optional "attested_device_actor"`

          default: attested_device_actor

        - `external_client_id: string`

        - `kid_hash: string`

        - `ip_address: optional string or null`

        - `user_agent: optional string or null`

    - `external_storage_id: string`

      Tagged ID of the activated External Storage

    - `id: optional string`

      Unique identifier for the activity e.g. 'activity_abcd1234'

    - `created_at: optional string`

      When this activity occurred.

      format: date-time

    - `organization_id: optional string or null`

      Organization ID this activity is associated with

    - `organization_uuid: optional string or null`

      Organization UUID where the activity occurred. Null when the activity is not tied to an organization (for example, login and logout events or calls to the Compliance API).

  - `OrgExternalStorageCreated object`

    An organization registered a storage bucket it owns as External Storage.

    - `type: optional "org_external_storage_created"`

      default: org_external_storage_created

    - `actor: APIActor or UserActor or UnauthenticatedUserActor or 9 more`

      - `APIActor object`

        - `type: optional "api_actor"`

          default: api_actor

        - `api_key_id: string`

        - `ip_address: string`

        - `user_agent: string`

      - `UserActor object`

        - `type: optional "user_actor"`

          default: user_actor

        - `email_address: string`

          format: email

        - `ip_address: string`

        - `user_agent: string`

        - `user_id: string`

      - `UnauthenticatedUserActor object`

        - `type: optional "unauthenticated_user_actor"`

          default: unauthenticated_user_actor

        - `ip_address: string`

        - `user_agent: string`

        - `unauthenticated_email_address: optional string or null`

          format: email

      - `AnthropicActor object`

        - `type: optional "anthropic_actor"`

          default: anthropic_actor

        - `email_address: optional string or null`

          format: email

      - `SystemActor object`

        Automated background processing performed by Anthropic systems, acting
        without a user or customer credential.

        - `type: optional "system_actor"`

          default: system_actor

        - `service: optional string or null`

          Name of the automated process that performed the action, when known.

      - `AgentActor object`

        An agent acting under its own identity rather than a user's.

        - `type: optional "agent_actor"`

          default: agent_actor

        - `agent_id: string`

          The agent's ID, such as "cagt_01HX...".

      - `AdminAPIKeyActor object`

        - `type: optional "admin_api_key_actor"`

          default: admin_api_key_actor

        - `admin_api_key_id: string`

        - `ip_address: string`

        - `user_agent: string`

      - `ServiceAccountActor object`

        - `type: optional "service_account_actor"`

          default: service_account_actor

        - `ip_address: string`

        - `service_account_id: string`

        - `user_agent: string`

      - `ScimDirectorySyncActor object`

        - `type: optional "scim_directory_sync_actor"`

          default: scim_directory_sync_actor

        - `directory_id: string`

        - `workos_event_id: string`

        - `idp_connection_type: optional string or null`

      - `FederatedIdentityActor object`

        A federated external workload authenticated via a verified OIDC token.

        Carries the verified issuer, subject, and audience claims from the
        presented JWT.

        - `type: optional "federated_identity_actor"`

          default: federated_identity_actor

        - `issuer: string`

        - `subject: string`

        - `audience: optional array of string`

        - `ip_address: optional string or null`

        - `user_agent: optional string or null`

      - `FederatedActor object`

        An external identity asserted by a trusted provider — a cloud-provider
        gateway or a customer-registered federation issuer — acting without an
        Anthropic-provisioned account or service account.

        - `type: optional "federated_actor"`

          default: federated_actor

        - `provider: Aws or Azure or Gcp or Oidc`

          - `Aws object`

            Asserting party: the AWS account the organization is bound to.

            - `type: optional "aws"`

              default: aws

            - `account_id: string`

            - `signed_principal: string`

              The AWS-signed ARN of the IAM principal that requested the token.

          - `Azure object`

            Asserting party: the Azure subscription the organization is bound to.

            - `type: optional "azure"`

              default: azure

            - `subscription_id: string`

          - `Gcp object`

            Asserting party: the GCP project the organization is bound to.

            - `type: optional "gcp"`

              default: gcp

            - `project_number: string`

          - `Oidc object`

            Asserting party: a customer-registered OIDC federation issuer.

            - `type: optional "oidc"`

              default: oidc

            - `issuer: optional string or null`

              The federation issuer's URL. Null when the presented credential failed verification.

        - `ip_address: optional string or null`

        - `subject: optional string or null`

          The provider's verified identifier for the caller; its form depends on the provider.

        - `user_agent: optional string or null`

      - `AttestedDeviceActor object`

        An attested mobile device authenticated via Apple App Attest.

        - `type: optional "attested_device_actor"`

          default: attested_device_actor

        - `external_client_id: string`

        - `kid_hash: string`

        - `ip_address: optional string or null`

        - `user_agent: optional string or null`

    - `external_storage_id: string`

      Tagged ID of the created External Storage

    - `provider_config: Aws or Gcp`

      The bucket's cloud provider and its settings there

      - `Aws object`

        An Amazon S3 bucket registered as External Storage.

        - `type: optional "aws"`

          default: aws

        - `account_id: string`

          ID of the AWS account that owns the bucket

        - `bucket_name: string`

          Name of the storage bucket

        - `region: string`

          AWS region of the bucket

      - `Gcp object`

        A Google Cloud Storage bucket registered as External Storage.

        - `type: optional "gcp"`

          default: gcp

        - `bucket_name: string`

          Name of the storage bucket

        - `project_number: string`

          Project number of the Google Cloud project that holds the bucket

        - `region: string`

          Google Cloud region of the bucket

    - `id: optional string`

      Unique identifier for the activity e.g. 'activity_abcd1234'

    - `created_at: optional string`

      When this activity occurred.

      format: date-time

    - `display_name: optional string or null`

      Display name of the External Storage; absent when none was set

    - `organization_id: optional string or null`

      Organization ID this activity is associated with

    - `organization_uuid: optional string or null`

      Organization UUID where the activity occurred. Null when the activity is not tied to an organization (for example, login and logout events or calls to the Compliance API).

    - `user_profile_id: optional string or null`

      Tagged ID of the user profile the External Storage is bound to; absent when it is not bound to one

  - `OrgExternalStorageDeleted object`

    An organization deleted its External Storage.

    - `type: optional "org_external_storage_deleted"`

      default: org_external_storage_deleted

    - `actor: APIActor or UserActor or UnauthenticatedUserActor or 9 more`

      - `APIActor object`

        - `type: optional "api_actor"`

          default: api_actor

        - `api_key_id: string`

        - `ip_address: string`

        - `user_agent: string`

      - `UserActor object`

        - `type: optional "user_actor"`

          default: user_actor

        - `email_address: string`

          format: email

        - `ip_address: string`

        - `user_agent: string`

        - `user_id: string`

      - `UnauthenticatedUserActor object`

        - `type: optional "unauthenticated_user_actor"`

          default: unauthenticated_user_actor

        - `ip_address: string`

        - `user_agent: string`

        - `unauthenticated_email_address: optional string or null`

          format: email

      - `AnthropicActor object`

        - `type: optional "anthropic_actor"`

          default: anthropic_actor

        - `email_address: optional string or null`

          format: email

      - `SystemActor object`

        Automated background processing performed by Anthropic systems, acting
        without a user or customer credential.

        - `type: optional "system_actor"`

          default: system_actor

        - `service: optional string or null`

          Name of the automated process that performed the action, when known.

      - `AgentActor object`

        An agent acting under its own identity rather than a user's.

        - `type: optional "agent_actor"`

          default: agent_actor

        - `agent_id: string`

          The agent's ID, such as "cagt_01HX...".

      - `AdminAPIKeyActor object`

        - `type: optional "admin_api_key_actor"`

          default: admin_api_key_actor

        - `admin_api_key_id: string`

        - `ip_address: string`

        - `user_agent: string`

      - `ServiceAccountActor object`

        - `type: optional "service_account_actor"`

          default: service_account_actor

        - `ip_address: string`

        - `service_account_id: string`

        - `user_agent: string`

      - `ScimDirectorySyncActor object`

        - `type: optional "scim_directory_sync_actor"`

          default: scim_directory_sync_actor

        - `directory_id: string`

        - `workos_event_id: string`

        - `idp_connection_type: optional string or null`

      - `FederatedIdentityActor object`

        A federated external workload authenticated via a verified OIDC token.

        Carries the verified issuer, subject, and audience claims from the
        presented JWT.

        - `type: optional "federated_identity_actor"`

          default: federated_identity_actor

        - `issuer: string`

        - `subject: string`

        - `audience: optional array of string`

        - `ip_address: optional string or null`

        - `user_agent: optional string or null`

      - `FederatedActor object`

        An external identity asserted by a trusted provider — a cloud-provider
        gateway or a customer-registered federation issuer — acting without an
        Anthropic-provisioned account or service account.

        - `type: optional "federated_actor"`

          default: federated_actor

        - `provider: Aws or Azure or Gcp or Oidc`

          - `Aws object`

            Asserting party: the AWS account the organization is bound to.

            - `type: optional "aws"`

              default: aws

            - `account_id: string`

            - `signed_principal: string`

              The AWS-signed ARN of the IAM principal that requested the token.

          - `Azure object`

            Asserting party: the Azure subscription the organization is bound to.

            - `type: optional "azure"`

              default: azure

            - `subscription_id: string`

          - `Gcp object`

            Asserting party: the GCP project the organization is bound to.

            - `type: optional "gcp"`

              default: gcp

            - `project_number: string`

          - `Oidc object`

            Asserting party: a customer-registered OIDC federation issuer.

            - `type: optional "oidc"`

              default: oidc

            - `issuer: optional string or null`

              The federation issuer's URL. Null when the presented credential failed verification.

        - `ip_address: optional string or null`

        - `subject: optional string or null`

          The provider's verified identifier for the caller; its form depends on the provider.

        - `user_agent: optional string or null`

      - `AttestedDeviceActor object`

        An attested mobile device authenticated via Apple App Attest.

        - `type: optional "attested_device_actor"`

          default: attested_device_actor

        - `external_client_id: string`

        - `kid_hash: string`

        - `ip_address: optional string or null`

        - `user_agent: optional string or null`

    - `external_storage_id: string`

      Tagged ID of the deleted External Storage

    - `id: optional string`

      Unique identifier for the activity e.g. 'activity_abcd1234'

    - `created_at: optional string`

      When this activity occurred.

      format: date-time

    - `organization_id: optional string or null`

      Organization ID this activity is associated with

    - `organization_uuid: optional string or null`

      Organization UUID where the activity occurred. Null when the activity is not tied to an organization (for example, login and logout events or calls to the Compliance API).

  - `OrgExternalStorageDraining object`

    External Storage began draining: the workspace update or archive that detached it left no workspace using it. Once that detach takes effect, no new data goes to the storage's bucket; the data already in the bucket is kept until it expires.

    - `type: optional "org_external_storage_draining"`

      default: org_external_storage_draining

    - `actor: APIActor or UserActor or UnauthenticatedUserActor or 9 more`

      - `APIActor object`

        - `type: optional "api_actor"`

          default: api_actor

        - `api_key_id: string`

        - `ip_address: string`

        - `user_agent: string`

      - `UserActor object`

        - `type: optional "user_actor"`

          default: user_actor

        - `email_address: string`

          format: email

        - `ip_address: string`

        - `user_agent: string`

        - `user_id: string`

      - `UnauthenticatedUserActor object`

        - `type: optional "unauthenticated_user_actor"`

          default: unauthenticated_user_actor

        - `ip_address: string`

        - `user_agent: string`

        - `unauthenticated_email_address: optional string or null`

          format: email

      - `AnthropicActor object`

        - `type: optional "anthropic_actor"`

          default: anthropic_actor

        - `email_address: optional string or null`

          format: email

      - `SystemActor object`

        Automated background processing performed by Anthropic systems, acting
        without a user or customer credential.

        - `type: optional "system_actor"`

          default: system_actor

        - `service: optional string or null`

          Name of the automated process that performed the action, when known.

      - `AgentActor object`

        An agent acting under its own identity rather than a user's.

        - `type: optional "agent_actor"`

          default: agent_actor

        - `agent_id: string`

          The agent's ID, such as "cagt_01HX...".

      - `AdminAPIKeyActor object`

        - `type: optional "admin_api_key_actor"`

          default: admin_api_key_actor

        - `admin_api_key_id: string`

        - `ip_address: string`

        - `user_agent: string`

      - `ServiceAccountActor object`

        - `type: optional "service_account_actor"`

          default: service_account_actor

        - `ip_address: string`

        - `service_account_id: string`

        - `user_agent: string`

      - `ScimDirectorySyncActor object`

        - `type: optional "scim_directory_sync_actor"`

          default: scim_directory_sync_actor

        - `directory_id: string`

        - `workos_event_id: string`

        - `idp_connection_type: optional string or null`

      - `FederatedIdentityActor object`

        A federated external workload authenticated via a verified OIDC token.

        Carries the verified issuer, subject, and audience claims from the
        presented JWT.

        - `type: optional "federated_identity_actor"`

          default: federated_identity_actor

        - `issuer: string`

        - `subject: string`

        - `audience: optional array of string`

        - `ip_address: optional string or null`

        - `user_agent: optional string or null`

      - `FederatedActor object`

        An external identity asserted by a trusted provider — a cloud-provider
        gateway or a customer-registered federation issuer — acting without an
        Anthropic-provisioned account or service account.

        - `type: optional "federated_actor"`

          default: federated_actor

        - `provider: Aws or Azure or Gcp or Oidc`

          - `Aws object`

            Asserting party: the AWS account the organization is bound to.

            - `type: optional "aws"`

              default: aws

            - `account_id: string`

            - `signed_principal: string`

              The AWS-signed ARN of the IAM principal that requested the token.

          - `Azure object`

            Asserting party: the Azure subscription the organization is bound to.

            - `type: optional "azure"`

              default: azure

            - `subscription_id: string`

          - `Gcp object`

            Asserting party: the GCP project the organization is bound to.

            - `type: optional "gcp"`

              default: gcp

            - `project_number: string`

          - `Oidc object`

            Asserting party: a customer-registered OIDC federation issuer.

            - `type: optional "oidc"`

              default: oidc

            - `issuer: optional string or null`

              The federation issuer's URL. Null when the presented credential failed verification.

        - `ip_address: optional string or null`

        - `subject: optional string or null`

          The provider's verified identifier for the caller; its form depends on the provider.

        - `user_agent: optional string or null`

      - `AttestedDeviceActor object`

        An attested mobile device authenticated via Apple App Attest.

        - `type: optional "attested_device_actor"`

          default: attested_device_actor

        - `external_client_id: string`

        - `kid_hash: string`

        - `ip_address: optional string or null`

        - `user_agent: optional string or null`

    - `external_storage_id: string`

      Tagged ID of the draining External Storage

    - `id: optional string`

      Unique identifier for the activity e.g. 'activity_abcd1234'

    - `created_at: optional string`

      When this activity occurred.

      format: date-time

    - `organization_id: optional string or null`

      Organization ID this activity is associated with

    - `organization_uuid: optional string or null`

      Organization UUID where the activity occurred. Null when the activity is not tied to an organization (for example, login and logout events or calls to the Compliance API).

  - `OrgExternalStorageUpdated object`

    An organization updated its External Storage.

    - `type: optional "org_external_storage_updated"`

      default: org_external_storage_updated

    - `actor: APIActor or UserActor or UnauthenticatedUserActor or 9 more`

      - `APIActor object`

        - `type: optional "api_actor"`

          default: api_actor

        - `api_key_id: string`

        - `ip_address: string`

        - `user_agent: string`

      - `UserActor object`

        - `type: optional "user_actor"`

          default: user_actor

        - `email_address: string`

          format: email

        - `ip_address: string`

        - `user_agent: string`

        - `user_id: string`

      - `UnauthenticatedUserActor object`

        - `type: optional "unauthenticated_user_actor"`

          default: unauthenticated_user_actor

        - `ip_address: string`

        - `user_agent: string`

        - `unauthenticated_email_address: optional string or null`

          format: email

      - `AnthropicActor object`

        - `type: optional "anthropic_actor"`

          default: anthropic_actor

        - `email_address: optional string or null`

          format: email

      - `SystemActor object`

        Automated background processing performed by Anthropic systems, acting
        without a user or customer credential.

        - `type: optional "system_actor"`

          default: system_actor

        - `service: optional string or null`

          Name of the automated process that performed the action, when known.

      - `AgentActor object`

        An agent acting under its own identity rather than a user's.

        - `type: optional "agent_actor"`

          default: agent_actor

        - `agent_id: string`

          The agent's ID, such as "cagt_01HX...".

      - `AdminAPIKeyActor object`

        - `type: optional "admin_api_key_actor"`

          default: admin_api_key_actor

        - `admin_api_key_id: string`

        - `ip_address: string`

        - `user_agent: string`

      - `ServiceAccountActor object`

        - `type: optional "service_account_actor"`

          default: service_account_actor

        - `ip_address: string`

        - `service_account_id: string`

        - `user_agent: string`

      - `ScimDirectorySyncActor object`

        - `type: optional "scim_directory_sync_actor"`

          default: scim_directory_sync_actor

        - `directory_id: string`

        - `workos_event_id: string`

        - `idp_connection_type: optional string or null`

      - `FederatedIdentityActor object`

        A federated external workload authenticated via a verified OIDC token.

        Carries the verified issuer, subject, and audience claims from the
        presented JWT.

        - `type: optional "federated_identity_actor"`

          default: federated_identity_actor

        - `issuer: string`

        - `subject: string`

        - `audience: optional array of string`

        - `ip_address: optional string or null`

        - `user_agent: optional string or null`

      - `FederatedActor object`

        An external identity asserted by a trusted provider — a cloud-provider
        gateway or a customer-registered federation issuer — acting without an
        Anthropic-provisioned account or service account.

        - `type: optional "federated_actor"`

          default: federated_actor

        - `provider: Aws or Azure or Gcp or Oidc`

          - `Aws object`

            Asserting party: the AWS account the organization is bound to.

            - `type: optional "aws"`

              default: aws

            - `account_id: string`

            - `signed_principal: string`

              The AWS-signed ARN of the IAM principal that requested the token.

          - `Azure object`

            Asserting party: the Azure subscription the organization is bound to.

            - `type: optional "azure"`

              default: azure

            - `subscription_id: string`

          - `Gcp object`

            Asserting party: the GCP project the organization is bound to.

            - `type: optional "gcp"`

              default: gcp

            - `project_number: string`

          - `Oidc object`

            Asserting party: a customer-registered OIDC federation issuer.

            - `type: optional "oidc"`

              default: oidc

            - `issuer: optional string or null`

              The federation issuer's URL. Null when the presented credential failed verification.

        - `ip_address: optional string or null`

        - `subject: optional string or null`

          The provider's verified identifier for the caller; its form depends on the provider.

        - `user_agent: optional string or null`

      - `AttestedDeviceActor object`

        An attested mobile device authenticated via Apple App Attest.

        - `type: optional "attested_device_actor"`

          default: attested_device_actor

        - `external_client_id: string`

        - `kid_hash: string`

        - `ip_address: optional string or null`

        - `user_agent: optional string or null`

    - `external_storage_id: string`

      Tagged ID of the updated External Storage

    - `id: optional string`

      Unique identifier for the activity e.g. 'activity_abcd1234'

    - `created_at: optional string`

      When this activity occurred.

      format: date-time

    - `organization_id: optional string or null`

      Organization ID this activity is associated with

    - `organization_uuid: optional string or null`

      Organization UUID where the activity occurred. Null when the activity is not tied to an organization (for example, login and logout events or calls to the Compliance API).

    - `updates: optional array of object`

      The fields this update set, including any set to the value they already had

      - `type: "display_name" or "unspecified"`

        The External Storage field the update set

        - `"display_name"`

        - `"unspecified"`

      - `current_value: optional string or null`

        Field value after the update; absent when the field has no value

      - `previous_value: optional string or null`

        Field value before the update; absent when the field had no value

  - `OrgHipaaArtifactsTermsAccepted object`

    An owner of the organization accepted the terms for using artifacts with the HIPAA configuration enabled.

    - `type: optional "org_hipaa_artifacts_terms_accepted"`

      default: org_hipaa_artifacts_terms_accepted

    - `actor: APIActor or UserActor or UnauthenticatedUserActor or 9 more`

      - `APIActor object`

        - `type: optional "api_actor"`

          default: api_actor

        - `api_key_id: string`

        - `ip_address: string`

        - `user_agent: string`

      - `UserActor object`

        - `type: optional "user_actor"`

          default: user_actor

        - `email_address: string`

          format: email

        - `ip_address: string`

        - `user_agent: string`

        - `user_id: string`

      - `UnauthenticatedUserActor object`

        - `type: optional "unauthenticated_user_actor"`

          default: unauthenticated_user_actor

        - `ip_address: string`

        - `user_agent: string`

        - `unauthenticated_email_address: optional string or null`

          format: email

      - `AnthropicActor object`

        - `type: optional "anthropic_actor"`

          default: anthropic_actor

        - `email_address: optional string or null`

          format: email

      - `SystemActor object`

        Automated background processing performed by Anthropic systems, acting
        without a user or customer credential.

        - `type: optional "system_actor"`

          default: system_actor

        - `service: optional string or null`

          Name of the automated process that performed the action, when known.

      - `AgentActor object`

        An agent acting under its own identity rather than a user's.

        - `type: optional "agent_actor"`

          default: agent_actor

        - `agent_id: string`

          The agent's ID, such as "cagt_01HX...".

      - `AdminAPIKeyActor object`

        - `type: optional "admin_api_key_actor"`

          default: admin_api_key_actor

        - `admin_api_key_id: string`

        - `ip_address: string`

        - `user_agent: string`

      - `ServiceAccountActor object`

        - `type: optional "service_account_actor"`

          default: service_account_actor

        - `ip_address: string`

        - `service_account_id: string`

        - `user_agent: string`

      - `ScimDirectorySyncActor object`

        - `type: optional "scim_directory_sync_actor"`

          default: scim_directory_sync_actor

        - `directory_id: string`

        - `workos_event_id: string`

        - `idp_connection_type: optional string or null`

      - `FederatedIdentityActor object`

        A federated external workload authenticated via a verified OIDC token.

        Carries the verified issuer, subject, and audience claims from the
        presented JWT.

        - `type: optional "federated_identity_actor"`

          default: federated_identity_actor

        - `issuer: string`

        - `subject: string`

        - `audience: optional array of string`

        - `ip_address: optional string or null`

        - `user_agent: optional string or null`

      - `FederatedActor object`

        An external identity asserted by a trusted provider — a cloud-provider
        gateway or a customer-registered federation issuer — acting without an
        Anthropic-provisioned account or service account.

        - `type: optional "federated_actor"`

          default: federated_actor

        - `provider: Aws or Azure or Gcp or Oidc`

          - `Aws object`

            Asserting party: the AWS account the organization is bound to.

            - `type: optional "aws"`

              default: aws

            - `account_id: string`

            - `signed_principal: string`

              The AWS-signed ARN of the IAM principal that requested the token.

          - `Azure object`

            Asserting party: the Azure subscription the organization is bound to.

            - `type: optional "azure"`

              default: azure

            - `subscription_id: string`

          - `Gcp object`

            Asserting party: the GCP project the organization is bound to.

            - `type: optional "gcp"`

              default: gcp

            - `project_number: string`

          - `Oidc object`

            Asserting party: a customer-registered OIDC federation issuer.

            - `type: optional "oidc"`

              default: oidc

            - `issuer: optional string or null`

              The federation issuer's URL. Null when the presented credential failed verification.

        - `ip_address: optional string or null`

        - `subject: optional string or null`

          The provider's verified identifier for the caller; its form depends on the provider.

        - `user_agent: optional string or null`

      - `AttestedDeviceActor object`

        An attested mobile device authenticated via Apple App Attest.

        - `type: optional "attested_device_actor"`

          default: attested_device_actor

        - `external_client_id: string`

        - `kid_hash: string`

        - `ip_address: optional string or null`

        - `user_agent: optional string or null`

    - `terms_content_hash: string`

      SHA-256 digest (hex) of the terms that were accepted.

    - `terms_version_label: string`

      Version label of the terms that were accepted, e.g. "2026-10-02".

    - `id: optional string`

      Unique identifier for the activity e.g. 'activity_abcd1234'

    - `created_at: optional string`

      When this activity occurred.

      format: date-time

    - `organization_id: optional string or null`

      Organization ID this activity is associated with

    - `organization_uuid: optional string or null`

      Organization UUID where the activity occurred. Null when the activity is not tied to an organization (for example, login and logout events or calls to the Compliance API).

  - `OrgHipaaClaudeCodeCoworkRestrictionsDeferred object`

    The HIPAA configuration for Claude Code (local mode) and Cowork (local mode) was left off for the organization when the configuration launched, and stays off until it is applied.

    - `type: optional "org_hipaa_claude_code_cowork_restrictions_deferred"`

      default: org_hipaa_claude_code_cowork_restrictions_deferred

    - `actor: APIActor or UserActor or UnauthenticatedUserActor or 9 more`

      - `APIActor object`

        - `type: optional "api_actor"`

          default: api_actor

        - `api_key_id: string`

        - `ip_address: string`

        - `user_agent: string`

      - `UserActor object`

        - `type: optional "user_actor"`

          default: user_actor

        - `email_address: string`

          format: email

        - `ip_address: string`

        - `user_agent: string`

        - `user_id: string`

      - `UnauthenticatedUserActor object`

        - `type: optional "unauthenticated_user_actor"`

          default: unauthenticated_user_actor

        - `ip_address: string`

        - `user_agent: string`

        - `unauthenticated_email_address: optional string or null`

          format: email

      - `AnthropicActor object`

        - `type: optional "anthropic_actor"`

          default: anthropic_actor

        - `email_address: optional string or null`

          format: email

      - `SystemActor object`

        Automated background processing performed by Anthropic systems, acting
        without a user or customer credential.

        - `type: optional "system_actor"`

          default: system_actor

        - `service: optional string or null`

          Name of the automated process that performed the action, when known.

      - `AgentActor object`

        An agent acting under its own identity rather than a user's.

        - `type: optional "agent_actor"`

          default: agent_actor

        - `agent_id: string`

          The agent's ID, such as "cagt_01HX...".

      - `AdminAPIKeyActor object`

        - `type: optional "admin_api_key_actor"`

          default: admin_api_key_actor

        - `admin_api_key_id: string`

        - `ip_address: string`

        - `user_agent: string`

      - `ServiceAccountActor object`

        - `type: optional "service_account_actor"`

          default: service_account_actor

        - `ip_address: string`

        - `service_account_id: string`

        - `user_agent: string`

      - `ScimDirectorySyncActor object`

        - `type: optional "scim_directory_sync_actor"`

          default: scim_directory_sync_actor

        - `directory_id: string`

        - `workos_event_id: string`

        - `idp_connection_type: optional string or null`

      - `FederatedIdentityActor object`

        A federated external workload authenticated via a verified OIDC token.

        Carries the verified issuer, subject, and audience claims from the
        presented JWT.

        - `type: optional "federated_identity_actor"`

          default: federated_identity_actor

        - `issuer: string`

        - `subject: string`

        - `audience: optional array of string`

        - `ip_address: optional string or null`

        - `user_agent: optional string or null`

      - `FederatedActor object`

        An external identity asserted by a trusted provider — a cloud-provider
        gateway or a customer-registered federation issuer — acting without an
        Anthropic-provisioned account or service account.

        - `type: optional "federated_actor"`

          default: federated_actor

        - `provider: Aws or Azure or Gcp or Oidc`

          - `Aws object`

            Asserting party: the AWS account the organization is bound to.

            - `type: optional "aws"`

              default: aws

            - `account_id: string`

            - `signed_principal: string`

              The AWS-signed ARN of the IAM principal that requested the token.

          - `Azure object`

            Asserting party: the Azure subscription the organization is bound to.

            - `type: optional "azure"`

              default: azure

            - `subscription_id: string`

          - `Gcp object`

            Asserting party: the GCP project the organization is bound to.

            - `type: optional "gcp"`

              default: gcp

            - `project_number: string`

          - `Oidc object`

            Asserting party: a customer-registered OIDC federation issuer.

            - `type: optional "oidc"`

              default: oidc

            - `issuer: optional string or null`

              The federation issuer's URL. Null when the presented credential failed verification.

        - `ip_address: optional string or null`

        - `subject: optional string or null`

          The provider's verified identifier for the caller; its form depends on the provider.

        - `user_agent: optional string or null`

      - `AttestedDeviceActor object`

        An attested mobile device authenticated via Apple App Attest.

        - `type: optional "attested_device_actor"`

          default: attested_device_actor

        - `external_client_id: string`

        - `kid_hash: string`

        - `ip_address: optional string or null`

        - `user_agent: optional string or null`

    - `id: optional string`

      Unique identifier for the activity e.g. 'activity_abcd1234'

    - `created_at: optional string`

      When this activity occurred.

      format: date-time

    - `organization_id: optional string or null`

      Organization ID this activity is associated with

    - `organization_uuid: optional string or null`

      Organization UUID where the activity occurred. Null when the activity is not tied to an organization (for example, login and logout events or calls to the Compliance API).

  - `OrgHipaaClaudeCodeCoworkRestrictionsEnabled object`

    The HIPAA configuration was applied to Claude Code (local mode) and Cowork (local mode) for the organization.

    - `type: optional "org_hipaa_claude_code_cowork_restrictions_enabled"`

      default: org_hipaa_claude_code_cowork_restrictions_enabled

    - `actor: APIActor or UserActor or UnauthenticatedUserActor or 9 more`

      - `APIActor object`

        - `type: optional "api_actor"`

          default: api_actor

        - `api_key_id: string`

        - `ip_address: string`

        - `user_agent: string`

      - `UserActor object`

        - `type: optional "user_actor"`

          default: user_actor

        - `email_address: string`

          format: email

        - `ip_address: string`

        - `user_agent: string`

        - `user_id: string`

      - `UnauthenticatedUserActor object`

        - `type: optional "unauthenticated_user_actor"`

          default: unauthenticated_user_actor

        - `ip_address: string`

        - `user_agent: string`

        - `unauthenticated_email_address: optional string or null`

          format: email

      - `AnthropicActor object`

        - `type: optional "anthropic_actor"`

          default: anthropic_actor

        - `email_address: optional string or null`

          format: email

      - `SystemActor object`

        Automated background processing performed by Anthropic systems, acting
        without a user or customer credential.

        - `type: optional "system_actor"`

          default: system_actor

        - `service: optional string or null`

          Name of the automated process that performed the action, when known.

      - `AgentActor object`

        An agent acting under its own identity rather than a user's.

        - `type: optional "agent_actor"`

          default: agent_actor

        - `agent_id: string`

          The agent's ID, such as "cagt_01HX...".

      - `AdminAPIKeyActor object`

        - `type: optional "admin_api_key_actor"`

          default: admin_api_key_actor

        - `admin_api_key_id: string`

        - `ip_address: string`

        - `user_agent: string`

      - `ServiceAccountActor object`

        - `type: optional "service_account_actor"`

          default: service_account_actor

        - `ip_address: string`

        - `service_account_id: string`

        - `user_agent: string`

      - `ScimDirectorySyncActor object`

        - `type: optional "scim_directory_sync_actor"`

          default: scim_directory_sync_actor

        - `directory_id: string`

        - `workos_event_id: string`

        - `idp_connection_type: optional string or null`

      - `FederatedIdentityActor object`

        A federated external workload authenticated via a verified OIDC token.

        Carries the verified issuer, subject, and audience claims from the
        presented JWT.

        - `type: optional "federated_identity_actor"`

          default: federated_identity_actor

        - `issuer: string`

        - `subject: string`

        - `audience: optional array of string`

        - `ip_address: optional string or null`

        - `user_agent: optional string or null`

      - `FederatedActor object`

        An external identity asserted by a trusted provider — a cloud-provider
        gateway or a customer-registered federation issuer — acting without an
        Anthropic-provisioned account or service account.

        - `type: optional "federated_actor"`

          default: federated_actor

        - `provider: Aws or Azure or Gcp or Oidc`

          - `Aws object`

            Asserting party: the AWS account the organization is bound to.

            - `type: optional "aws"`

              default: aws

            - `account_id: string`

            - `signed_principal: string`

              The AWS-signed ARN of the IAM principal that requested the token.

          - `Azure object`

            Asserting party: the Azure subscription the organization is bound to.

            - `type: optional "azure"`

              default: azure

            - `subscription_id: string`

          - `Gcp object`

            Asserting party: the GCP project the organization is bound to.

            - `type: optional "gcp"`

              default: gcp

            - `project_number: string`

          - `Oidc object`

            Asserting party: a customer-registered OIDC federation issuer.

            - `type: optional "oidc"`

              default: oidc

            - `issuer: optional string or null`

              The federation issuer's URL. Null when the presented credential failed verification.

        - `ip_address: optional string or null`

        - `subject: optional string or null`

          The provider's verified identifier for the caller; its form depends on the provider.

        - `user_agent: optional string or null`

      - `AttestedDeviceActor object`

        An attested mobile device authenticated via Apple App Attest.

        - `type: optional "attested_device_actor"`

          default: attested_device_actor

        - `external_client_id: string`

        - `kid_hash: string`

        - `ip_address: optional string or null`

        - `user_agent: optional string or null`

    - `reason: "admin_opt_in" or "enabled_by_anthropic" or "unspecified"`

      Why the HIPAA configuration was applied: "admin_opt_in" when an administrator of the organization applied it, "enabled_by_anthropic" when Anthropic applied it for the organization.

      - `"admin_opt_in"`

      - `"enabled_by_anthropic"`

      - `"unspecified"`

    - `id: optional string`

      Unique identifier for the activity e.g. 'activity_abcd1234'

    - `created_at: optional string`

      When this activity occurred.

      format: date-time

    - `organization_id: optional string or null`

      Organization ID this activity is associated with

    - `organization_uuid: optional string or null`

      Organization UUID where the activity occurred. Null when the activity is not tied to an organization (for example, login and logout events or calls to the Compliance API).

  - `OrgHipaaFullConfigurationEnabled object`

    The unified HIPAA configuration, which extends the HIPAA configuration to unified Claude, Claude Code cloud sessions and other cloud features, was enabled for the organization.

    - `type: optional "org_hipaa_full_configuration_enabled"`

      default: org_hipaa_full_configuration_enabled

    - `actor: APIActor or UserActor or UnauthenticatedUserActor or 9 more`

      - `APIActor object`

        - `type: optional "api_actor"`

          default: api_actor

        - `api_key_id: string`

        - `ip_address: string`

        - `user_agent: string`

      - `UserActor object`

        - `type: optional "user_actor"`

          default: user_actor

        - `email_address: string`

          format: email

        - `ip_address: string`

        - `user_agent: string`

        - `user_id: string`

      - `UnauthenticatedUserActor object`

        - `type: optional "unauthenticated_user_actor"`

          default: unauthenticated_user_actor

        - `ip_address: string`

        - `user_agent: string`

        - `unauthenticated_email_address: optional string or null`

          format: email

      - `AnthropicActor object`

        - `type: optional "anthropic_actor"`

          default: anthropic_actor

        - `email_address: optional string or null`

          format: email

      - `SystemActor object`

        Automated background processing performed by Anthropic systems, acting
        without a user or customer credential.

        - `type: optional "system_actor"`

          default: system_actor

        - `service: optional string or null`

          Name of the automated process that performed the action, when known.

      - `AgentActor object`

        An agent acting under its own identity rather than a user's.

        - `type: optional "agent_actor"`

          default: agent_actor

        - `agent_id: string`

          The agent's ID, such as "cagt_01HX...".

      - `AdminAPIKeyActor object`

        - `type: optional "admin_api_key_actor"`

          default: admin_api_key_actor

        - `admin_api_key_id: string`

        - `ip_address: string`

        - `user_agent: string`

      - `ServiceAccountActor object`

        - `type: optional "service_account_actor"`

          default: service_account_actor

        - `ip_address: string`

        - `service_account_id: string`

        - `user_agent: string`

      - `ScimDirectorySyncActor object`

        - `type: optional "scim_directory_sync_actor"`

          default: scim_directory_sync_actor

        - `directory_id: string`

        - `workos_event_id: string`

        - `idp_connection_type: optional string or null`

      - `FederatedIdentityActor object`

        A federated external workload authenticated via a verified OIDC token.

        Carries the verified issuer, subject, and audience claims from the
        presented JWT.

        - `type: optional "federated_identity_actor"`

          default: federated_identity_actor

        - `issuer: string`

        - `subject: string`

        - `audience: optional array of string`

        - `ip_address: optional string or null`

        - `user_agent: optional string or null`

      - `FederatedActor object`

        An external identity asserted by a trusted provider — a cloud-provider
        gateway or a customer-registered federation issuer — acting without an
        Anthropic-provisioned account or service account.

        - `type: optional "federated_actor"`

          default: federated_actor

        - `provider: Aws or Azure or Gcp or Oidc`

          - `Aws object`

            Asserting party: the AWS account the organization is bound to.

            - `type: optional "aws"`

              default: aws

            - `account_id: string`

            - `signed_principal: string`

              The AWS-signed ARN of the IAM principal that requested the token.

          - `Azure object`

            Asserting party: the Azure subscription the organization is bound to.

            - `type: optional "azure"`

              default: azure

            - `subscription_id: string`

          - `Gcp object`

            Asserting party: the GCP project the organization is bound to.

            - `type: optional "gcp"`

              default: gcp

            - `project_number: string`

          - `Oidc object`

            Asserting party: a customer-registered OIDC federation issuer.

            - `type: optional "oidc"`

              default: oidc

            - `issuer: optional string or null`

              The federation issuer's URL. Null when the presented credential failed verification.

        - `ip_address: optional string or null`

        - `subject: optional string or null`

          The provider's verified identifier for the caller; its form depends on the provider.

        - `user_agent: optional string or null`

      - `AttestedDeviceActor object`

        An attested mobile device authenticated via Apple App Attest.

        - `type: optional "attested_device_actor"`

          default: attested_device_actor

        - `external_client_id: string`

        - `kid_hash: string`

        - `ip_address: optional string or null`

        - `user_agent: optional string or null`

    - `reason: "admin_opt_in" or "enabled_by_anthropic" or "unspecified"`

      Why the unified HIPAA configuration was enabled: "admin_opt_in" when an administrator of the organization enabled it, "enabled_by_anthropic" when Anthropic enabled it for the organization.

      - `"admin_opt_in"`

      - `"enabled_by_anthropic"`

      - `"unspecified"`

    - `id: optional string`

      Unique identifier for the activity e.g. 'activity_abcd1234'

    - `acknowledgement_version_label: optional string or null`

      Version label of the acknowledgement text that the administrator was shown and agreed to when enabling the unified HIPAA configuration; absent when Anthropic enabled the configuration.

    - `baa_content_hash: optional string or null`

      SHA-256 digest (hex) of the Business Associate Agreement that the administrator accepted when enabling the unified HIPAA configuration; absent when no agreement was accepted at that step, for example because Anthropic enabled the configuration.

    - `baa_version_label: optional string or null`

      Version label of the Business Associate Agreement that the administrator accepted when enabling the unified HIPAA configuration, e.g. "2026-05-06"; absent when no agreement was accepted at that step, for example because Anthropic enabled the configuration.

    - `created_at: optional string`

      When this activity occurred.

      format: date-time

    - `organization_id: optional string or null`

      Organization ID this activity is associated with

    - `organization_uuid: optional string or null`

      Organization UUID where the activity occurred. Null when the activity is not tied to an organization (for example, login and logout events or calls to the Compliance API).

  - `OrgHipaaSelfServeEnabled object`

    A primary owner accepted the Business Associate Agreement and enabled the HIPAA configuration for the organization through the self-serve flow.

    - `type: optional "org_hipaa_self_serve_enabled"`

      default: org_hipaa_self_serve_enabled

    - `actor: APIActor or UserActor or UnauthenticatedUserActor or 9 more`

      - `APIActor object`

        - `type: optional "api_actor"`

          default: api_actor

        - `api_key_id: string`

        - `ip_address: string`

        - `user_agent: string`

      - `UserActor object`

        - `type: optional "user_actor"`

          default: user_actor

        - `email_address: string`

          format: email

        - `ip_address: string`

        - `user_agent: string`

        - `user_id: string`

      - `UnauthenticatedUserActor object`

        - `type: optional "unauthenticated_user_actor"`

          default: unauthenticated_user_actor

        - `ip_address: string`

        - `user_agent: string`

        - `unauthenticated_email_address: optional string or null`

          format: email

      - `AnthropicActor object`

        - `type: optional "anthropic_actor"`

          default: anthropic_actor

        - `email_address: optional string or null`

          format: email

      - `SystemActor object`

        Automated background processing performed by Anthropic systems, acting
        without a user or customer credential.

        - `type: optional "system_actor"`

          default: system_actor

        - `service: optional string or null`

          Name of the automated process that performed the action, when known.

      - `AgentActor object`

        An agent acting under its own identity rather than a user's.

        - `type: optional "agent_actor"`

          default: agent_actor

        - `agent_id: string`

          The agent's ID, such as "cagt_01HX...".

      - `AdminAPIKeyActor object`

        - `type: optional "admin_api_key_actor"`

          default: admin_api_key_actor

        - `admin_api_key_id: string`

        - `ip_address: string`

        - `user_agent: string`

      - `ServiceAccountActor object`

        - `type: optional "service_account_actor"`

          default: service_account_actor

        - `ip_address: string`

        - `service_account_id: string`

        - `user_agent: string`

      - `ScimDirectorySyncActor object`

        - `type: optional "scim_directory_sync_actor"`

          default: scim_directory_sync_actor

        - `directory_id: string`

        - `workos_event_id: string`

        - `idp_connection_type: optional string or null`

      - `FederatedIdentityActor object`

        A federated external workload authenticated via a verified OIDC token.

        Carries the verified issuer, subject, and audience claims from the
        presented JWT.

        - `type: optional "federated_identity_actor"`

          default: federated_identity_actor

        - `issuer: string`

        - `subject: string`

        - `audience: optional array of string`

        - `ip_address: optional string or null`

        - `user_agent: optional string or null`

      - `FederatedActor object`

        An external identity asserted by a trusted provider — a cloud-provider
        gateway or a customer-registered federation issuer — acting without an
        Anthropic-provisioned account or service account.

        - `type: optional "federated_actor"`

          default: federated_actor

        - `provider: Aws or Azure or Gcp or Oidc`

          - `Aws object`

            Asserting party: the AWS account the organization is bound to.

            - `type: optional "aws"`

              default: aws

            - `account_id: string`

            - `signed_principal: string`

              The AWS-signed ARN of the IAM principal that requested the token.

          - `Azure object`

            Asserting party: the Azure subscription the organization is bound to.

            - `type: optional "azure"`

              default: azure

            - `subscription_id: string`

          - `Gcp object`

            Asserting party: the GCP project the organization is bound to.

            - `type: optional "gcp"`

              default: gcp

            - `project_number: string`

          - `Oidc object`

            Asserting party: a customer-registered OIDC federation issuer.

            - `type: optional "oidc"`

              default: oidc

            - `issuer: optional string or null`

              The federation issuer's URL. Null when the presented credential failed verification.

        - `ip_address: optional string or null`

        - `subject: optional string or null`

          The provider's verified identifier for the caller; its form depends on the provider.

        - `user_agent: optional string or null`

      - `AttestedDeviceActor object`

        An attested mobile device authenticated via Apple App Attest.

        - `type: optional "attested_device_actor"`

          default: attested_device_actor

        - `external_client_id: string`

        - `kid_hash: string`

        - `ip_address: optional string or null`

        - `user_agent: optional string or null`

    - `baa_content_hash: string`

      SHA-256 digest (hex) of the Business Associate Agreement that was accepted.

    - `baa_version_label: string`

      Version label of the Business Associate Agreement that was accepted, e.g. "2026-05-06".

    - `setup_guide_content_hash: string`

      SHA-256 digest (hex) of the HIPAA setup guide that was current when the HIPAA configuration was enabled.

    - `id: optional string`

      Unique identifier for the activity e.g. 'activity_abcd1234'

    - `created_at: optional string`

      When this activity occurred.

      format: date-time

    - `organization_id: optional string or null`

      Organization ID this activity is associated with

    - `organization_uuid: optional string or null`

      Organization UUID where the activity occurred. Null when the activity is not tied to an organization (for example, login and logout events or calls to the Compliance API).

  - `OrgIPRestrictionCreated object`

    Organization IP restriction was created.

    - `type: optional "org_ip_restriction_created"`

      default: org_ip_restriction_created

    - `actor: APIActor or UserActor or UnauthenticatedUserActor or 9 more`

      - `APIActor object`

        - `type: optional "api_actor"`

          default: api_actor

        - `api_key_id: string`

        - `ip_address: string`

        - `user_agent: string`

      - `UserActor object`

        - `type: optional "user_actor"`

          default: user_actor

        - `email_address: string`

          format: email

        - `ip_address: string`

        - `user_agent: string`

        - `user_id: string`

      - `UnauthenticatedUserActor object`

        - `type: optional "unauthenticated_user_actor"`

          default: unauthenticated_user_actor

        - `ip_address: string`

        - `user_agent: string`

        - `unauthenticated_email_address: optional string or null`

          format: email

      - `AnthropicActor object`

        - `type: optional "anthropic_actor"`

          default: anthropic_actor

        - `email_address: optional string or null`

          format: email

      - `SystemActor object`

        Automated background processing performed by Anthropic systems, acting
        without a user or customer credential.

        - `type: optional "system_actor"`

          default: system_actor

        - `service: optional string or null`

          Name of the automated process that performed the action, when known.

      - `AgentActor object`

        An agent acting under its own identity rather than a user's.

        - `type: optional "agent_actor"`

          default: agent_actor

        - `agent_id: string`

          The agent's ID, such as "cagt_01HX...".

      - `AdminAPIKeyActor object`

        - `type: optional "admin_api_key_actor"`

          default: admin_api_key_actor

        - `admin_api_key_id: string`

        - `ip_address: string`

        - `user_agent: string`

      - `ServiceAccountActor object`

        - `type: optional "service_account_actor"`

          default: service_account_actor

        - `ip_address: string`

        - `service_account_id: string`

        - `user_agent: string`

      - `ScimDirectorySyncActor object`

        - `type: optional "scim_directory_sync_actor"`

          default: scim_directory_sync_actor

        - `directory_id: string`

        - `workos_event_id: string`

        - `idp_connection_type: optional string or null`

      - `FederatedIdentityActor object`

        A federated external workload authenticated via a verified OIDC token.

        Carries the verified issuer, subject, and audience claims from the
        presented JWT.

        - `type: optional "federated_identity_actor"`

          default: federated_identity_actor

        - `issuer: string`

        - `subject: string`

        - `audience: optional array of string`

        - `ip_address: optional string or null`

        - `user_agent: optional string or null`

      - `FederatedActor object`

        An external identity asserted by a trusted provider — a cloud-provider
        gateway or a customer-registered federation issuer — acting without an
        Anthropic-provisioned account or service account.

        - `type: optional "federated_actor"`

          default: federated_actor

        - `provider: Aws or Azure or Gcp or Oidc`

          - `Aws object`

            Asserting party: the AWS account the organization is bound to.

            - `type: optional "aws"`

              default: aws

            - `account_id: string`

            - `signed_principal: string`

              The AWS-signed ARN of the IAM principal that requested the token.

          - `Azure object`

            Asserting party: the Azure subscription the organization is bound to.

            - `type: optional "azure"`

              default: azure

            - `subscription_id: string`

          - `Gcp object`

            Asserting party: the GCP project the organization is bound to.

            - `type: optional "gcp"`

              default: gcp

            - `project_number: string`

          - `Oidc object`

            Asserting party: a customer-registered OIDC federation issuer.

            - `type: optional "oidc"`

              default: oidc

            - `issuer: optional string or null`

              The federation issuer's URL. Null when the presented credential failed verification.

        - `ip_address: optional string or null`

        - `subject: optional string or null`

          The provider's verified identifier for the caller; its form depends on the provider.

        - `user_agent: optional string or null`

      - `AttestedDeviceActor object`

        An attested mobile device authenticated via Apple App Attest.

        - `type: optional "attested_device_actor"`

          default: attested_device_actor

        - `external_client_id: string`

        - `kid_hash: string`

        - `ip_address: optional string or null`

        - `user_agent: optional string or null`

    - `id: optional string`

      Unique identifier for the activity e.g. 'activity_abcd1234'

    - `created_at: optional string`

      When this activity occurred.

      format: date-time

    - `ip_range: optional string or null`

      The IP range added to the allowlist, e.g. "192.0.2.0/24", which is not enforced while it is inactive or the IP allowlist is turned off; absent for activities recorded before this field was added.

    - `ip_range_active: optional boolean or null`

      Whether the IP range is active on the allowlist (true) or saved but inactive (false) when it was added; absent for activities recorded before this field was added.

    - `organization_id: optional string or null`

      Organization ID this activity is associated with

    - `organization_uuid: optional string or null`

      Organization UUID where the activity occurred. Null when the activity is not tied to an organization (for example, login and logout events or calls to the Compliance API).

  - `OrgIPRestrictionDeleted object`

    Organization IP restriction was deleted.

    - `type: optional "org_ip_restriction_deleted"`

      default: org_ip_restriction_deleted

    - `actor: APIActor or UserActor or UnauthenticatedUserActor or 9 more`

      - `APIActor object`

        - `type: optional "api_actor"`

          default: api_actor

        - `api_key_id: string`

        - `ip_address: string`

        - `user_agent: string`

      - `UserActor object`

        - `type: optional "user_actor"`

          default: user_actor

        - `email_address: string`

          format: email

        - `ip_address: string`

        - `user_agent: string`

        - `user_id: string`

      - `UnauthenticatedUserActor object`

        - `type: optional "unauthenticated_user_actor"`

          default: unauthenticated_user_actor

        - `ip_address: string`

        - `user_agent: string`

        - `unauthenticated_email_address: optional string or null`

          format: email

      - `AnthropicActor object`

        - `type: optional "anthropic_actor"`

          default: anthropic_actor

        - `email_address: optional string or null`

          format: email

      - `SystemActor object`

        Automated background processing performed by Anthropic systems, acting
        without a user or customer credential.

        - `type: optional "system_actor"`

          default: system_actor

        - `service: optional string or null`

          Name of the automated process that performed the action, when known.

      - `AgentActor object`

        An agent acting under its own identity rather than a user's.

        - `type: optional "agent_actor"`

          default: agent_actor

        - `agent_id: string`

          The agent's ID, such as "cagt_01HX...".

      - `AdminAPIKeyActor object`

        - `type: optional "admin_api_key_actor"`

          default: admin_api_key_actor

        - `admin_api_key_id: string`

        - `ip_address: string`

        - `user_agent: string`

      - `ServiceAccountActor object`

        - `type: optional "service_account_actor"`

          default: service_account_actor

        - `ip_address: string`

        - `service_account_id: string`

        - `user_agent: string`

      - `ScimDirectorySyncActor object`

        - `type: optional "scim_directory_sync_actor"`

          default: scim_directory_sync_actor

        - `directory_id: string`

        - `workos_event_id: string`

        - `idp_connection_type: optional string or null`

      - `FederatedIdentityActor object`

        A federated external workload authenticated via a verified OIDC token.

        Carries the verified issuer, subject, and audience claims from the
        presented JWT.

        - `type: optional "federated_identity_actor"`

          default: federated_identity_actor

        - `issuer: string`

        - `subject: string`

        - `audience: optional array of string`

        - `ip_address: optional string or null`

        - `user_agent: optional string or null`

      - `FederatedActor object`

        An external identity asserted by a trusted provider — a cloud-provider
        gateway or a customer-registered federation issuer — acting without an
        Anthropic-provisioned account or service account.

        - `type: optional "federated_actor"`

          default: federated_actor

        - `provider: Aws or Azure or Gcp or Oidc`

          - `Aws object`

            Asserting party: the AWS account the organization is bound to.

            - `type: optional "aws"`

              default: aws

            - `account_id: string`

            - `signed_principal: string`

              The AWS-signed ARN of the IAM principal that requested the token.

          - `Azure object`

            Asserting party: the Azure subscription the organization is bound to.

            - `type: optional "azure"`

              default: azure

            - `subscription_id: string`

          - `Gcp object`

            Asserting party: the GCP project the organization is bound to.

            - `type: optional "gcp"`

              default: gcp

            - `project_number: string`

          - `Oidc object`

            Asserting party: a customer-registered OIDC federation issuer.

            - `type: optional "oidc"`

              default: oidc

            - `issuer: optional string or null`

              The federation issuer's URL. Null when the presented credential failed verification.

        - `ip_address: optional string or null`

        - `subject: optional string or null`

          The provider's verified identifier for the caller; its form depends on the provider.

        - `user_agent: optional string or null`

      - `AttestedDeviceActor object`

        An attested mobile device authenticated via Apple App Attest.

        - `type: optional "attested_device_actor"`

          default: attested_device_actor

        - `external_client_id: string`

        - `kid_hash: string`

        - `ip_address: optional string or null`

        - `user_agent: optional string or null`

    - `id: optional string`

      Unique identifier for the activity e.g. 'activity_abcd1234'

    - `created_at: optional string`

      When this activity occurred.

      format: date-time

    - `ip_range: optional string or null`

      The IP range removed from the allowlist, e.g. "192.0.2.0/24"; absent for activities recorded before this field was added.

    - `ip_range_active: optional boolean or null`

      Whether the IP range was active on the allowlist (true) or saved but inactive (false) before it was removed; absent for activities recorded before this field was added.

    - `organization_id: optional string or null`

      Organization ID this activity is associated with

    - `organization_uuid: optional string or null`

      Organization UUID where the activity occurred. Null when the activity is not tied to an organization (for example, login and logout events or calls to the Compliance API).

  - `OrgIPRestrictionUpdated object`

    Organization IP restriction was updated.

    - `type: optional "org_ip_restriction_updated"`

      default: org_ip_restriction_updated

    - `actor: APIActor or UserActor or UnauthenticatedUserActor or 9 more`

      - `APIActor object`

        - `type: optional "api_actor"`

          default: api_actor

        - `api_key_id: string`

        - `ip_address: string`

        - `user_agent: string`

      - `UserActor object`

        - `type: optional "user_actor"`

          default: user_actor

        - `email_address: string`

          format: email

        - `ip_address: string`

        - `user_agent: string`

        - `user_id: string`

      - `UnauthenticatedUserActor object`

        - `type: optional "unauthenticated_user_actor"`

          default: unauthenticated_user_actor

        - `ip_address: string`

        - `user_agent: string`

        - `unauthenticated_email_address: optional string or null`

          format: email

      - `AnthropicActor object`

        - `type: optional "anthropic_actor"`

          default: anthropic_actor

        - `email_address: optional string or null`

          format: email

      - `SystemActor object`

        Automated background processing performed by Anthropic systems, acting
        without a user or customer credential.

        - `type: optional "system_actor"`

          default: system_actor

        - `service: optional string or null`

          Name of the automated process that performed the action, when known.

      - `AgentActor object`

        An agent acting under its own identity rather than a user's.

        - `type: optional "agent_actor"`

          default: agent_actor

        - `agent_id: string`

          The agent's ID, such as "cagt_01HX...".

      - `AdminAPIKeyActor object`

        - `type: optional "admin_api_key_actor"`

          default: admin_api_key_actor

        - `admin_api_key_id: string`

        - `ip_address: string`

        - `user_agent: string`

      - `ServiceAccountActor object`

        - `type: optional "service_account_actor"`

          default: service_account_actor

        - `ip_address: string`

        - `service_account_id: string`

        - `user_agent: string`

      - `ScimDirectorySyncActor object`

        - `type: optional "scim_directory_sync_actor"`

          default: scim_directory_sync_actor

        - `directory_id: string`

        - `workos_event_id: string`

        - `idp_connection_type: optional string or null`

      - `FederatedIdentityActor object`

        A federated external workload authenticated via a verified OIDC token.

        Carries the verified issuer, subject, and audience claims from the
        presented JWT.

        - `type: optional "federated_identity_actor"`

          default: federated_identity_actor

        - `issuer: string`

        - `subject: string`

        - `audience: optional array of string`

        - `ip_address: optional string or null`

        - `user_agent: optional string or null`

      - `FederatedActor object`

        An external identity asserted by a trusted provider — a cloud-provider
        gateway or a customer-registered federation issuer — acting without an
        Anthropic-provisioned account or service account.

        - `type: optional "federated_actor"`

          default: federated_actor

        - `provider: Aws or Azure or Gcp or Oidc`

          - `Aws object`

            Asserting party: the AWS account the organization is bound to.

            - `type: optional "aws"`

              default: aws

            - `account_id: string`

            - `signed_principal: string`

              The AWS-signed ARN of the IAM principal that requested the token.

          - `Azure object`

            Asserting party: the Azure subscription the organization is bound to.

            - `type: optional "azure"`

              default: azure

            - `subscription_id: string`

          - `Gcp object`

            Asserting party: the GCP project the organization is bound to.

            - `type: optional "gcp"`

              default: gcp

            - `project_number: string`

          - `Oidc object`

            Asserting party: a customer-registered OIDC federation issuer.

            - `type: optional "oidc"`

              default: oidc

            - `issuer: optional string or null`

              The federation issuer's URL. Null when the presented credential failed verification.

        - `ip_address: optional string or null`

        - `subject: optional string or null`

          The provider's verified identifier for the caller; its form depends on the provider.

        - `user_agent: optional string or null`

      - `AttestedDeviceActor object`

        An attested mobile device authenticated via Apple App Attest.

        - `type: optional "attested_device_actor"`

          default: attested_device_actor

        - `external_client_id: string`

        - `kid_hash: string`

        - `ip_address: optional string or null`

        - `user_agent: optional string or null`

    - `id: optional string`

      Unique identifier for the activity e.g. 'activity_abcd1234'

    - `created_at: optional string`

      When this activity occurred.

      format: date-time

    - `ip_allowlist_console_enforced: optional boolean or null`

      Whether the organization's IP allowlist also applies to its IP allowlist settings page (true), or people who can change the allowlist may open that page from any address (false), after this change; absent when the change was not to this setting, and for activities recorded before this field was added.

    - `ip_allowlist_enabled: optional boolean or null`

      Whether the organization's IP allowlist is turned on (true) or off (false) after this change; absent when the change did not turn the IP allowlist on or off, and for activities recorded before this field was added.

    - `ip_range: optional string or null`

      The IP range this change applied to, as it is after the change, e.g. "192.0.2.0/24"; absent when the change was not to an individual IP range, and for activities recorded before this field was added.

    - `ip_range_active: optional boolean or null`

      Whether the IP range is active on the allowlist (true) or saved but inactive (false) after this change; absent when the change did not turn the range on or off.

    - `organization_id: optional string or null`

      Organization ID this activity is associated with

    - `organization_uuid: optional string or null`

      Organization UUID where the activity occurred. Null when the activity is not tied to an organization (for example, login and logout events or calls to the Compliance API).

    - `previous_ip_range: optional string or null`

      The IP range before this change; absent unless the range itself was changed.

  - `OrgIdpConnectionCreated object`

    An identity provider connection was added to the parent organization.

    - `type: optional "org_idp_connection_created"`

      default: org_idp_connection_created

    - `actor: APIActor or UserActor or UnauthenticatedUserActor or 9 more`

      - `APIActor object`

        - `type: optional "api_actor"`

          default: api_actor

        - `api_key_id: string`

        - `ip_address: string`

        - `user_agent: string`

      - `UserActor object`

        - `type: optional "user_actor"`

          default: user_actor

        - `email_address: string`

          format: email

        - `ip_address: string`

        - `user_agent: string`

        - `user_id: string`

      - `UnauthenticatedUserActor object`

        - `type: optional "unauthenticated_user_actor"`

          default: unauthenticated_user_actor

        - `ip_address: string`

        - `user_agent: string`

        - `unauthenticated_email_address: optional string or null`

          format: email

      - `AnthropicActor object`

        - `type: optional "anthropic_actor"`

          default: anthropic_actor

        - `email_address: optional string or null`

          format: email

      - `SystemActor object`

        Automated background processing performed by Anthropic systems, acting
        without a user or customer credential.

        - `type: optional "system_actor"`

          default: system_actor

        - `service: optional string or null`

          Name of the automated process that performed the action, when known.

      - `AgentActor object`

        An agent acting under its own identity rather than a user's.

        - `type: optional "agent_actor"`

          default: agent_actor

        - `agent_id: string`

          The agent's ID, such as "cagt_01HX...".

      - `AdminAPIKeyActor object`

        - `type: optional "admin_api_key_actor"`

          default: admin_api_key_actor

        - `admin_api_key_id: string`

        - `ip_address: string`

        - `user_agent: string`

      - `ServiceAccountActor object`

        - `type: optional "service_account_actor"`

          default: service_account_actor

        - `ip_address: string`

        - `service_account_id: string`

        - `user_agent: string`

      - `ScimDirectorySyncActor object`

        - `type: optional "scim_directory_sync_actor"`

          default: scim_directory_sync_actor

        - `directory_id: string`

        - `workos_event_id: string`

        - `idp_connection_type: optional string or null`

      - `FederatedIdentityActor object`

        A federated external workload authenticated via a verified OIDC token.

        Carries the verified issuer, subject, and audience claims from the
        presented JWT.

        - `type: optional "federated_identity_actor"`

          default: federated_identity_actor

        - `issuer: string`

        - `subject: string`

        - `audience: optional array of string`

        - `ip_address: optional string or null`

        - `user_agent: optional string or null`

      - `FederatedActor object`

        An external identity asserted by a trusted provider — a cloud-provider
        gateway or a customer-registered federation issuer — acting without an
        Anthropic-provisioned account or service account.

        - `type: optional "federated_actor"`

          default: federated_actor

        - `provider: Aws or Azure or Gcp or Oidc`

          - `Aws object`

            Asserting party: the AWS account the organization is bound to.

            - `type: optional "aws"`

              default: aws

            - `account_id: string`

            - `signed_principal: string`

              The AWS-signed ARN of the IAM principal that requested the token.

          - `Azure object`

            Asserting party: the Azure subscription the organization is bound to.

            - `type: optional "azure"`

              default: azure

            - `subscription_id: string`

          - `Gcp object`

            Asserting party: the GCP project the organization is bound to.

            - `type: optional "gcp"`

              default: gcp

            - `project_number: string`

          - `Oidc object`

            Asserting party: a customer-registered OIDC federation issuer.

            - `type: optional "oidc"`

              default: oidc

            - `issuer: optional string or null`

              The federation issuer's URL. Null when the presented credential failed verification.

        - `ip_address: optional string or null`

        - `subject: optional string or null`

          The provider's verified identifier for the caller; its form depends on the provider.

        - `user_agent: optional string or null`

      - `AttestedDeviceActor object`

        An attested mobile device authenticated via Apple App Attest.

        - `type: optional "attested_device_actor"`

          default: attested_device_actor

        - `external_client_id: string`

        - `kid_hash: string`

        - `ip_address: optional string or null`

        - `user_agent: optional string or null`

    - `display_name: string`

      The display name the administrator gave the connection.

    - `idp_connection_id: string`

      The identity provider connection that was created, e.g. "idpc_01Ab...".

    - `id: optional string`

      Unique identifier for the activity e.g. 'activity_abcd1234'

    - `created_at: optional string`

      When this activity occurred.

      format: date-time

    - `organization_id: optional string or null`

      Organization ID this activity is associated with

    - `organization_uuid: optional string or null`

      Organization UUID where the activity occurred. Null when the activity is not tied to an organization (for example, login and logout events or calls to the Compliance API).

  - `OrgIdpConnectionDeleted object`

    An identity provider connection was removed from the parent organization, along with the settings that referenced it.

    - `type: optional "org_idp_connection_deleted"`

      default: org_idp_connection_deleted

    - `actor: APIActor or UserActor or UnauthenticatedUserActor or 9 more`

      - `APIActor object`

        - `type: optional "api_actor"`

          default: api_actor

        - `api_key_id: string`

        - `ip_address: string`

        - `user_agent: string`

      - `UserActor object`

        - `type: optional "user_actor"`

          default: user_actor

        - `email_address: string`

          format: email

        - `ip_address: string`

        - `user_agent: string`

        - `user_id: string`

      - `UnauthenticatedUserActor object`

        - `type: optional "unauthenticated_user_actor"`

          default: unauthenticated_user_actor

        - `ip_address: string`

        - `user_agent: string`

        - `unauthenticated_email_address: optional string or null`

          format: email

      - `AnthropicActor object`

        - `type: optional "anthropic_actor"`

          default: anthropic_actor

        - `email_address: optional string or null`

          format: email

      - `SystemActor object`

        Automated background processing performed by Anthropic systems, acting
        without a user or customer credential.

        - `type: optional "system_actor"`

          default: system_actor

        - `service: optional string or null`

          Name of the automated process that performed the action, when known.

      - `AgentActor object`

        An agent acting under its own identity rather than a user's.

        - `type: optional "agent_actor"`

          default: agent_actor

        - `agent_id: string`

          The agent's ID, such as "cagt_01HX...".

      - `AdminAPIKeyActor object`

        - `type: optional "admin_api_key_actor"`

          default: admin_api_key_actor

        - `admin_api_key_id: string`

        - `ip_address: string`

        - `user_agent: string`

      - `ServiceAccountActor object`

        - `type: optional "service_account_actor"`

          default: service_account_actor

        - `ip_address: string`

        - `service_account_id: string`

        - `user_agent: string`

      - `ScimDirectorySyncActor object`

        - `type: optional "scim_directory_sync_actor"`

          default: scim_directory_sync_actor

        - `directory_id: string`

        - `workos_event_id: string`

        - `idp_connection_type: optional string or null`

      - `FederatedIdentityActor object`

        A federated external workload authenticated via a verified OIDC token.

        Carries the verified issuer, subject, and audience claims from the
        presented JWT.

        - `type: optional "federated_identity_actor"`

          default: federated_identity_actor

        - `issuer: string`

        - `subject: string`

        - `audience: optional array of string`

        - `ip_address: optional string or null`

        - `user_agent: optional string or null`

      - `FederatedActor object`

        An external identity asserted by a trusted provider — a cloud-provider
        gateway or a customer-registered federation issuer — acting without an
        Anthropic-provisioned account or service account.

        - `type: optional "federated_actor"`

          default: federated_actor

        - `provider: Aws or Azure or Gcp or Oidc`

          - `Aws object`

            Asserting party: the AWS account the organization is bound to.

            - `type: optional "aws"`

              default: aws

            - `account_id: string`

            - `signed_principal: string`

              The AWS-signed ARN of the IAM principal that requested the token.

          - `Azure object`

            Asserting party: the Azure subscription the organization is bound to.

            - `type: optional "azure"`

              default: azure

            - `subscription_id: string`

          - `Gcp object`

            Asserting party: the GCP project the organization is bound to.

            - `type: optional "gcp"`

              default: gcp

            - `project_number: string`

          - `Oidc object`

            Asserting party: a customer-registered OIDC federation issuer.

            - `type: optional "oidc"`

              default: oidc

            - `issuer: optional string or null`

              The federation issuer's URL. Null when the presented credential failed verification.

        - `ip_address: optional string or null`

        - `subject: optional string or null`

          The provider's verified identifier for the caller; its form depends on the provider.

        - `user_agent: optional string or null`

      - `AttestedDeviceActor object`

        An attested mobile device authenticated via Apple App Attest.

        - `type: optional "attested_device_actor"`

          default: attested_device_actor

        - `external_client_id: string`

        - `kid_hash: string`

        - `ip_address: optional string or null`

        - `user_agent: optional string or null`

    - `directory_removed: boolean`

      Whether a directory sync connection was removed with the connection.

    - `display_name: string`

      The connection's display name at the time of deletion.

    - `idp_connection_id: string`

      The identity provider connection that was deleted, e.g. "idpc_01Ab...".

    - `id: optional string`

      Unique identifier for the activity e.g. 'activity_abcd1234'

    - `created_at: optional string`

      When this activity occurred.

      format: date-time

    - `organization_id: optional string or null`

      Organization ID this activity is associated with

    - `organization_uuid: optional string or null`

      Organization UUID where the activity occurred. Null when the activity is not tied to an organization (for example, login and logout events or calls to the Compliance API).

    - `role_mappings_removed: optional array of object`

      Group-to-role mappings that were removed with the connection.

      - `idp_group_name: string`

        Name of the identity provider group the mapping matched.

      - `role: string`

        The role members of the group were given.

      - `organization_uuid: optional string or null`

        The UUID of the organization the mapping belonged to. Not set on events recorded before this field existed.

      - `organization_id: string`

        **Deprecated**

        The organization the mapping belonged to, e.g. "org_01Ab...". Deprecated: use organization_uuid instead.

    - `seat_tier_mappings_removed: optional array of object`

      Group-to-seat-tier mappings that were removed with the connection.

      - `idp_group_name: string`

        Name of the identity provider group the mapping matched.

      - `seat_tier: string`

        The seat tier members of the group were given.

      - `organization_uuid: optional string or null`

        The UUID of the organization the mapping belonged to. Not set on events recorded before this field existed.

      - `organization_id: string`

        **Deprecated**

        The organization the mapping belonged to, e.g. "org_01Ab...". Deprecated: use organization_uuid instead.

    - `unrouted_domains: optional array of string`

      Verified domains whose single sign-on was routed through this connection; they no longer route anywhere.

  - `OrgIdpConnectionUpdated object`

    An identity provider connection's settings were changed.

    - `type: optional "org_idp_connection_updated"`

      default: org_idp_connection_updated

    - `action: "renamed" or "shown_at_sign_in_changed" or "sso_restricted_to_scim_directory_members_changed" or "unspecified"`

      Which setting was changed.

      - `"renamed"`

      - `"shown_at_sign_in_changed"`

      - `"sso_restricted_to_scim_directory_members_changed"`

      - `"unspecified"`

    - `actor: APIActor or UserActor or UnauthenticatedUserActor or 9 more`

      - `APIActor object`

        - `type: optional "api_actor"`

          default: api_actor

        - `api_key_id: string`

        - `ip_address: string`

        - `user_agent: string`

      - `UserActor object`

        - `type: optional "user_actor"`

          default: user_actor

        - `email_address: string`

          format: email

        - `ip_address: string`

        - `user_agent: string`

        - `user_id: string`

      - `UnauthenticatedUserActor object`

        - `type: optional "unauthenticated_user_actor"`

          default: unauthenticated_user_actor

        - `ip_address: string`

        - `user_agent: string`

        - `unauthenticated_email_address: optional string or null`

          format: email

      - `AnthropicActor object`

        - `type: optional "anthropic_actor"`

          default: anthropic_actor

        - `email_address: optional string or null`

          format: email

      - `SystemActor object`

        Automated background processing performed by Anthropic systems, acting
        without a user or customer credential.

        - `type: optional "system_actor"`

          default: system_actor

        - `service: optional string or null`

          Name of the automated process that performed the action, when known.

      - `AgentActor object`

        An agent acting under its own identity rather than a user's.

        - `type: optional "agent_actor"`

          default: agent_actor

        - `agent_id: string`

          The agent's ID, such as "cagt_01HX...".

      - `AdminAPIKeyActor object`

        - `type: optional "admin_api_key_actor"`

          default: admin_api_key_actor

        - `admin_api_key_id: string`

        - `ip_address: string`

        - `user_agent: string`

      - `ServiceAccountActor object`

        - `type: optional "service_account_actor"`

          default: service_account_actor

        - `ip_address: string`

        - `service_account_id: string`

        - `user_agent: string`

      - `ScimDirectorySyncActor object`

        - `type: optional "scim_directory_sync_actor"`

          default: scim_directory_sync_actor

        - `directory_id: string`

        - `workos_event_id: string`

        - `idp_connection_type: optional string or null`

      - `FederatedIdentityActor object`

        A federated external workload authenticated via a verified OIDC token.

        Carries the verified issuer, subject, and audience claims from the
        presented JWT.

        - `type: optional "federated_identity_actor"`

          default: federated_identity_actor

        - `issuer: string`

        - `subject: string`

        - `audience: optional array of string`

        - `ip_address: optional string or null`

        - `user_agent: optional string or null`

      - `FederatedActor object`

        An external identity asserted by a trusted provider — a cloud-provider
        gateway or a customer-registered federation issuer — acting without an
        Anthropic-provisioned account or service account.

        - `type: optional "federated_actor"`

          default: federated_actor

        - `provider: Aws or Azure or Gcp or Oidc`

          - `Aws object`

            Asserting party: the AWS account the organization is bound to.

            - `type: optional "aws"`

              default: aws

            - `account_id: string`

            - `signed_principal: string`

              The AWS-signed ARN of the IAM principal that requested the token.

          - `Azure object`

            Asserting party: the Azure subscription the organization is bound to.

            - `type: optional "azure"`

              default: azure

            - `subscription_id: string`

          - `Gcp object`

            Asserting party: the GCP project the organization is bound to.

            - `type: optional "gcp"`

              default: gcp

            - `project_number: string`

          - `Oidc object`

            Asserting party: a customer-registered OIDC federation issuer.

            - `type: optional "oidc"`

              default: oidc

            - `issuer: optional string or null`

              The federation issuer's URL. Null when the presented credential failed verification.

        - `ip_address: optional string or null`

        - `subject: optional string or null`

          The provider's verified identifier for the caller; its form depends on the provider.

        - `user_agent: optional string or null`

      - `AttestedDeviceActor object`

        An attested mobile device authenticated via Apple App Attest.

        - `type: optional "attested_device_actor"`

          default: attested_device_actor

        - `external_client_id: string`

        - `kid_hash: string`

        - `ip_address: optional string or null`

        - `user_agent: optional string or null`

    - `display_name: string`

      The connection's display name after the change.

    - `idp_connection_id: string`

      The identity provider connection that was changed, e.g. "idpc_01Ab...".

    - `id: optional string`

      Unique identifier for the activity e.g. 'activity_abcd1234'

    - `created_at: optional string`

      When this activity occurred.

      format: date-time

    - `organization_id: optional string or null`

      Organization ID this activity is associated with

    - `organization_uuid: optional string or null`

      Organization UUID where the activity occurred. Null when the activity is not tied to an organization (for example, login and logout events or calls to the Compliance API).

    - `shown_at_sign_in: optional boolean or null`

      After the change, whether the sign-in page offers the connection. Set only when action is shown_at_sign_in_changed.

    - `sso_restricted_to_scim_directory_members: optional boolean or null`

      After the change, whether sign-in with the connection is limited to the people its SCIM directory lists as active, apart from primary owners and parent organization owners. Set only when action is sso_restricted_to_scim_directory_members_changed.

  - `OrgInviteLinkDisabled object`

    Organization invite link was disabled.

    - `type: optional "org_invite_link_disabled"`

      default: org_invite_link_disabled

    - `actor: APIActor or UserActor or UnauthenticatedUserActor or 9 more`

      - `APIActor object`

        - `type: optional "api_actor"`

          default: api_actor

        - `api_key_id: string`

        - `ip_address: string`

        - `user_agent: string`

      - `UserActor object`

        - `type: optional "user_actor"`

          default: user_actor

        - `email_address: string`

          format: email

        - `ip_address: string`

        - `user_agent: string`

        - `user_id: string`

      - `UnauthenticatedUserActor object`

        - `type: optional "unauthenticated_user_actor"`

          default: unauthenticated_user_actor

        - `ip_address: string`

        - `user_agent: string`

        - `unauthenticated_email_address: optional string or null`

          format: email

      - `AnthropicActor object`

        - `type: optional "anthropic_actor"`

          default: anthropic_actor

        - `email_address: optional string or null`

          format: email

      - `SystemActor object`

        Automated background processing performed by Anthropic systems, acting
        without a user or customer credential.

        - `type: optional "system_actor"`

          default: system_actor

        - `service: optional string or null`

          Name of the automated process that performed the action, when known.

      - `AgentActor object`

        An agent acting under its own identity rather than a user's.

        - `type: optional "agent_actor"`

          default: agent_actor

        - `agent_id: string`

          The agent's ID, such as "cagt_01HX...".

      - `AdminAPIKeyActor object`

        - `type: optional "admin_api_key_actor"`

          default: admin_api_key_actor

        - `admin_api_key_id: string`

        - `ip_address: string`

        - `user_agent: string`

      - `ServiceAccountActor object`

        - `type: optional "service_account_actor"`

          default: service_account_actor

        - `ip_address: string`

        - `service_account_id: string`

        - `user_agent: string`

      - `ScimDirectorySyncActor object`

        - `type: optional "scim_directory_sync_actor"`

          default: scim_directory_sync_actor

        - `directory_id: string`

        - `workos_event_id: string`

        - `idp_connection_type: optional string or null`

      - `FederatedIdentityActor object`

        A federated external workload authenticated via a verified OIDC token.

        Carries the verified issuer, subject, and audience claims from the
        presented JWT.

        - `type: optional "federated_identity_actor"`

          default: federated_identity_actor

        - `issuer: string`

        - `subject: string`

        - `audience: optional array of string`

        - `ip_address: optional string or null`

        - `user_agent: optional string or null`

      - `FederatedActor object`

        An external identity asserted by a trusted provider — a cloud-provider
        gateway or a customer-registered federation issuer — acting without an
        Anthropic-provisioned account or service account.

        - `type: optional "federated_actor"`

          default: federated_actor

        - `provider: Aws or Azure or Gcp or Oidc`

          - `Aws object`

            Asserting party: the AWS account the organization is bound to.

            - `type: optional "aws"`

              default: aws

            - `account_id: string`

            - `signed_principal: string`

              The AWS-signed ARN of the IAM principal that requested the token.

          - `Azure object`

            Asserting party: the Azure subscription the organization is bound to.

            - `type: optional "azure"`

              default: azure

            - `subscription_id: string`

          - `Gcp object`

            Asserting party: the GCP project the organization is bound to.

            - `type: optional "gcp"`

              default: gcp

            - `project_number: string`

          - `Oidc object`

            Asserting party: a customer-registered OIDC federation issuer.

            - `type: optional "oidc"`

              default: oidc

            - `issuer: optional string or null`

              The federation issuer's URL. Null when the presented credential failed verification.

        - `ip_address: optional string or null`

        - `subject: optional string or null`

          The provider's verified identifier for the caller; its form depends on the provider.

        - `user_agent: optional string or null`

      - `AttestedDeviceActor object`

        An attested mobile device authenticated via Apple App Attest.

        - `type: optional "attested_device_actor"`

          default: attested_device_actor

        - `external_client_id: string`

        - `kid_hash: string`

        - `ip_address: optional string or null`

        - `user_agent: optional string or null`

    - `id: optional string`

      Unique identifier for the activity e.g. 'activity_abcd1234'

    - `created_at: optional string`

      When this activity occurred.

      format: date-time

    - `organization_id: optional string or null`

      Organization ID this activity is associated with

    - `organization_uuid: optional string or null`

      Organization UUID where the activity occurred. Null when the activity is not tied to an organization (for example, login and logout events or calls to the Compliance API).

  - `OrgInviteLinkGenerated object`

    Organization invite link was generated.

    - `type: optional "org_invite_link_generated"`

      default: org_invite_link_generated

    - `actor: APIActor or UserActor or UnauthenticatedUserActor or 9 more`

      - `APIActor object`

        - `type: optional "api_actor"`

          default: api_actor

        - `api_key_id: string`

        - `ip_address: string`

        - `user_agent: string`

      - `UserActor object`

        - `type: optional "user_actor"`

          default: user_actor

        - `email_address: string`

          format: email

        - `ip_address: string`

        - `user_agent: string`

        - `user_id: string`

      - `UnauthenticatedUserActor object`

        - `type: optional "unauthenticated_user_actor"`

          default: unauthenticated_user_actor

        - `ip_address: string`

        - `user_agent: string`

        - `unauthenticated_email_address: optional string or null`

          format: email

      - `AnthropicActor object`

        - `type: optional "anthropic_actor"`

          default: anthropic_actor

        - `email_address: optional string or null`

          format: email

      - `SystemActor object`

        Automated background processing performed by Anthropic systems, acting
        without a user or customer credential.

        - `type: optional "system_actor"`

          default: system_actor

        - `service: optional string or null`

          Name of the automated process that performed the action, when known.

      - `AgentActor object`

        An agent acting under its own identity rather than a user's.

        - `type: optional "agent_actor"`

          default: agent_actor

        - `agent_id: string`

          The agent's ID, such as "cagt_01HX...".

      - `AdminAPIKeyActor object`

        - `type: optional "admin_api_key_actor"`

          default: admin_api_key_actor

        - `admin_api_key_id: string`

        - `ip_address: string`

        - `user_agent: string`

      - `ServiceAccountActor object`

        - `type: optional "service_account_actor"`

          default: service_account_actor

        - `ip_address: string`

        - `service_account_id: string`

        - `user_agent: string`

      - `ScimDirectorySyncActor object`

        - `type: optional "scim_directory_sync_actor"`

          default: scim_directory_sync_actor

        - `directory_id: string`

        - `workos_event_id: string`

        - `idp_connection_type: optional string or null`

      - `FederatedIdentityActor object`

        A federated external workload authenticated via a verified OIDC token.

        Carries the verified issuer, subject, and audience claims from the
        presented JWT.

        - `type: optional "federated_identity_actor"`

          default: federated_identity_actor

        - `issuer: string`

        - `subject: string`

        - `audience: optional array of string`

        - `ip_address: optional string or null`

        - `user_agent: optional string or null`

      - `FederatedActor object`

        An external identity asserted by a trusted provider — a cloud-provider
        gateway or a customer-registered federation issuer — acting without an
        Anthropic-provisioned account or service account.

        - `type: optional "federated_actor"`

          default: federated_actor

        - `provider: Aws or Azure or Gcp or Oidc`

          - `Aws object`

            Asserting party: the AWS account the organization is bound to.

            - `type: optional "aws"`

              default: aws

            - `account_id: string`

            - `signed_principal: string`

              The AWS-signed ARN of the IAM principal that requested the token.

          - `Azure object`

            Asserting party: the Azure subscription the organization is bound to.

            - `type: optional "azure"`

              default: azure

            - `subscription_id: string`

          - `Gcp object`

            Asserting party: the GCP project the organization is bound to.

            - `type: optional "gcp"`

              default: gcp

            - `project_number: string`

          - `Oidc object`

            Asserting party: a customer-registered OIDC federation issuer.

            - `type: optional "oidc"`

              default: oidc

            - `issuer: optional string or null`

              The federation issuer's URL. Null when the presented credential failed verification.

        - `ip_address: optional string or null`

        - `subject: optional string or null`

          The provider's verified identifier for the caller; its form depends on the provider.

        - `user_agent: optional string or null`

      - `AttestedDeviceActor object`

        An attested mobile device authenticated via Apple App Attest.

        - `type: optional "attested_device_actor"`

          default: attested_device_actor

        - `external_client_id: string`

        - `kid_hash: string`

        - `ip_address: optional string or null`

        - `user_agent: optional string or null`

    - `id: optional string`

      Unique identifier for the activity e.g. 'activity_abcd1234'

    - `created_at: optional string`

      When this activity occurred.

      format: date-time

    - `organization_id: optional string or null`

      Organization ID this activity is associated with

    - `organization_uuid: optional string or null`

      Organization UUID where the activity occurred. Null when the activity is not tied to an organization (for example, login and logout events or calls to the Compliance API).

  - `OrgInviteLinkRegenerated object`

    Organization invite link was regenerated (previous link invalidated).

    - `type: optional "org_invite_link_regenerated"`

      default: org_invite_link_regenerated

    - `actor: APIActor or UserActor or UnauthenticatedUserActor or 9 more`

      - `APIActor object`

        - `type: optional "api_actor"`

          default: api_actor

        - `api_key_id: string`

        - `ip_address: string`

        - `user_agent: string`

      - `UserActor object`

        - `type: optional "user_actor"`

          default: user_actor

        - `email_address: string`

          format: email

        - `ip_address: string`

        - `user_agent: string`

        - `user_id: string`

      - `UnauthenticatedUserActor object`

        - `type: optional "unauthenticated_user_actor"`

          default: unauthenticated_user_actor

        - `ip_address: string`

        - `user_agent: string`

        - `unauthenticated_email_address: optional string or null`

          format: email

      - `AnthropicActor object`

        - `type: optional "anthropic_actor"`

          default: anthropic_actor

        - `email_address: optional string or null`

          format: email

      - `SystemActor object`

        Automated background processing performed by Anthropic systems, acting
        without a user or customer credential.

        - `type: optional "system_actor"`

          default: system_actor

        - `service: optional string or null`

          Name of the automated process that performed the action, when known.

      - `AgentActor object`

        An agent acting under its own identity rather than a user's.

        - `type: optional "agent_actor"`

          default: agent_actor

        - `agent_id: string`

          The agent's ID, such as "cagt_01HX...".

      - `AdminAPIKeyActor object`

        - `type: optional "admin_api_key_actor"`

          default: admin_api_key_actor

        - `admin_api_key_id: string`

        - `ip_address: string`

        - `user_agent: string`

      - `ServiceAccountActor object`

        - `type: optional "service_account_actor"`

          default: service_account_actor

        - `ip_address: string`

        - `service_account_id: string`

        - `user_agent: string`

      - `ScimDirectorySyncActor object`

        - `type: optional "scim_directory_sync_actor"`

          default: scim_directory_sync_actor

        - `directory_id: string`

        - `workos_event_id: string`

        - `idp_connection_type: optional string or null`

      - `FederatedIdentityActor object`

        A federated external workload authenticated via a verified OIDC token.

        Carries the verified issuer, subject, and audience claims from the
        presented JWT.

        - `type: optional "federated_identity_actor"`

          default: federated_identity_actor

        - `issuer: string`

        - `subject: string`

        - `audience: optional array of string`

        - `ip_address: optional string or null`

        - `user_agent: optional string or null`

      - `FederatedActor object`

        An external identity asserted by a trusted provider — a cloud-provider
        gateway or a customer-registered federation issuer — acting without an
        Anthropic-provisioned account or service account.

        - `type: optional "federated_actor"`

          default: federated_actor

        - `provider: Aws or Azure or Gcp or Oidc`

          - `Aws object`

            Asserting party: the AWS account the organization is bound to.

            - `type: optional "aws"`

              default: aws

            - `account_id: string`

            - `signed_principal: string`

              The AWS-signed ARN of the IAM principal that requested the token.

          - `Azure object`

            Asserting party: the Azure subscription the organization is bound to.

            - `type: optional "azure"`

              default: azure

            - `subscription_id: string`

          - `Gcp object`

            Asserting party: the GCP project the organization is bound to.

            - `type: optional "gcp"`

              default: gcp

            - `project_number: string`

          - `Oidc object`

            Asserting party: a customer-registered OIDC federation issuer.

            - `type: optional "oidc"`

              default: oidc

            - `issuer: optional string or null`

              The federation issuer's URL. Null when the presented credential failed verification.

        - `ip_address: optional string or null`

        - `subject: optional string or null`

          The provider's verified identifier for the caller; its form depends on the provider.

        - `user_agent: optional string or null`

      - `AttestedDeviceActor object`

        An attested mobile device authenticated via Apple App Attest.

        - `type: optional "attested_device_actor"`

          default: attested_device_actor

        - `external_client_id: string`

        - `kid_hash: string`

        - `ip_address: optional string or null`

        - `user_agent: optional string or null`

    - `id: optional string`

      Unique identifier for the activity e.g. 'activity_abcd1234'

    - `created_at: optional string`

      When this activity occurred.

      format: date-time

    - `organization_id: optional string or null`

      Organization ID this activity is associated with

    - `organization_uuid: optional string or null`

      Organization UUID where the activity occurred. Null when the activity is not tied to an organization (for example, login and logout events or calls to the Compliance API).

  - `OrgInviteViewed object`

    An organization invite was viewed.

    - `type: optional "org_invite_viewed"`

      default: org_invite_viewed

    - `actor: APIActor or UserActor or UnauthenticatedUserActor or 9 more`

      - `APIActor object`

        - `type: optional "api_actor"`

          default: api_actor

        - `api_key_id: string`

        - `ip_address: string`

        - `user_agent: string`

      - `UserActor object`

        - `type: optional "user_actor"`

          default: user_actor

        - `email_address: string`

          format: email

        - `ip_address: string`

        - `user_agent: string`

        - `user_id: string`

      - `UnauthenticatedUserActor object`

        - `type: optional "unauthenticated_user_actor"`

          default: unauthenticated_user_actor

        - `ip_address: string`

        - `user_agent: string`

        - `unauthenticated_email_address: optional string or null`

          format: email

      - `AnthropicActor object`

        - `type: optional "anthropic_actor"`

          default: anthropic_actor

        - `email_address: optional string or null`

          format: email

      - `SystemActor object`

        Automated background processing performed by Anthropic systems, acting
        without a user or customer credential.

        - `type: optional "system_actor"`

          default: system_actor

        - `service: optional string or null`

          Name of the automated process that performed the action, when known.

      - `AgentActor object`

        An agent acting under its own identity rather than a user's.

        - `type: optional "agent_actor"`

          default: agent_actor

        - `agent_id: string`

          The agent's ID, such as "cagt_01HX...".

      - `AdminAPIKeyActor object`

        - `type: optional "admin_api_key_actor"`

          default: admin_api_key_actor

        - `admin_api_key_id: string`

        - `ip_address: string`

        - `user_agent: string`

      - `ServiceAccountActor object`

        - `type: optional "service_account_actor"`

          default: service_account_actor

        - `ip_address: string`

        - `service_account_id: string`

        - `user_agent: string`

      - `ScimDirectorySyncActor object`

        - `type: optional "scim_directory_sync_actor"`

          default: scim_directory_sync_actor

        - `directory_id: string`

        - `workos_event_id: string`

        - `idp_connection_type: optional string or null`

      - `FederatedIdentityActor object`

        A federated external workload authenticated via a verified OIDC token.

        Carries the verified issuer, subject, and audience claims from the
        presented JWT.

        - `type: optional "federated_identity_actor"`

          default: federated_identity_actor

        - `issuer: string`

        - `subject: string`

        - `audience: optional array of string`

        - `ip_address: optional string or null`

        - `user_agent: optional string or null`

      - `FederatedActor object`

        An external identity asserted by a trusted provider — a cloud-provider
        gateway or a customer-registered federation issuer — acting without an
        Anthropic-provisioned account or service account.

        - `type: optional "federated_actor"`

          default: federated_actor

        - `provider: Aws or Azure or Gcp or Oidc`

          - `Aws object`

            Asserting party: the AWS account the organization is bound to.

            - `type: optional "aws"`

              default: aws

            - `account_id: string`

            - `signed_principal: string`

              The AWS-signed ARN of the IAM principal that requested the token.

          - `Azure object`

            Asserting party: the Azure subscription the organization is bound to.

            - `type: optional "azure"`

              default: azure

            - `subscription_id: string`

          - `Gcp object`

            Asserting party: the GCP project the organization is bound to.

            - `type: optional "gcp"`

              default: gcp

            - `project_number: string`

          - `Oidc object`

            Asserting party: a customer-registered OIDC federation issuer.

            - `type: optional "oidc"`

              default: oidc

            - `issuer: optional string or null`

              The federation issuer's URL. Null when the presented credential failed verification.

        - `ip_address: optional string or null`

        - `subject: optional string or null`

          The provider's verified identifier for the caller; its form depends on the provider.

        - `user_agent: optional string or null`

      - `AttestedDeviceActor object`

        An attested mobile device authenticated via Apple App Attest.

        - `type: optional "attested_device_actor"`

          default: attested_device_actor

        - `external_client_id: string`

        - `kid_hash: string`

        - `ip_address: optional string or null`

        - `user_agent: optional string or null`

    - `invite_id: string`

      Tagged ID of the viewed invite

    - `id: optional string`

      Unique identifier for the activity e.g. 'activity_abcd1234'

    - `created_at: optional string`

      When this activity occurred.

      format: date-time

    - `organization_id: optional string or null`

      Organization ID this activity is associated with

    - `organization_uuid: optional string or null`

      Organization UUID where the activity occurred. Null when the activity is not tied to an organization (for example, login and logout events or calls to the Compliance API).

  - `OrgInvitesListed object`

    Organization invites were listed.

    - `type: optional "org_invites_listed"`

      default: org_invites_listed

    - `actor: APIActor or UserActor or UnauthenticatedUserActor or 9 more`

      - `APIActor object`

        - `type: optional "api_actor"`

          default: api_actor

        - `api_key_id: string`

        - `ip_address: string`

        - `user_agent: string`

      - `UserActor object`

        - `type: optional "user_actor"`

          default: user_actor

        - `email_address: string`

          format: email

        - `ip_address: string`

        - `user_agent: string`

        - `user_id: string`

      - `UnauthenticatedUserActor object`

        - `type: optional "unauthenticated_user_actor"`

          default: unauthenticated_user_actor

        - `ip_address: string`

        - `user_agent: string`

        - `unauthenticated_email_address: optional string or null`

          format: email

      - `AnthropicActor object`

        - `type: optional "anthropic_actor"`

          default: anthropic_actor

        - `email_address: optional string or null`

          format: email

      - `SystemActor object`

        Automated background processing performed by Anthropic systems, acting
        without a user or customer credential.

        - `type: optional "system_actor"`

          default: system_actor

        - `service: optional string or null`

          Name of the automated process that performed the action, when known.

      - `AgentActor object`

        An agent acting under its own identity rather than a user's.

        - `type: optional "agent_actor"`

          default: agent_actor

        - `agent_id: string`

          The agent's ID, such as "cagt_01HX...".

      - `AdminAPIKeyActor object`

        - `type: optional "admin_api_key_actor"`

          default: admin_api_key_actor

        - `admin_api_key_id: string`

        - `ip_address: string`

        - `user_agent: string`

      - `ServiceAccountActor object`

        - `type: optional "service_account_actor"`

          default: service_account_actor

        - `ip_address: string`

        - `service_account_id: string`

        - `user_agent: string`

      - `ScimDirectorySyncActor object`

        - `type: optional "scim_directory_sync_actor"`

          default: scim_directory_sync_actor

        - `directory_id: string`

        - `workos_event_id: string`

        - `idp_connection_type: optional string or null`

      - `FederatedIdentityActor object`

        A federated external workload authenticated via a verified OIDC token.

        Carries the verified issuer, subject, and audience claims from the
        presented JWT.

        - `type: optional "federated_identity_actor"`

          default: federated_identity_actor

        - `issuer: string`

        - `subject: string`

        - `audience: optional array of string`

        - `ip_address: optional string or null`

        - `user_agent: optional string or null`

      - `FederatedActor object`

        An external identity asserted by a trusted provider — a cloud-provider
        gateway or a customer-registered federation issuer — acting without an
        Anthropic-provisioned account or service account.

        - `type: optional "federated_actor"`

          default: federated_actor

        - `provider: Aws or Azure or Gcp or Oidc`

          - `Aws object`

            Asserting party: the AWS account the organization is bound to.

            - `type: optional "aws"`

              default: aws

            - `account_id: string`

            - `signed_principal: string`

              The AWS-signed ARN of the IAM principal that requested the token.

          - `Azure object`

            Asserting party: the Azure subscription the organization is bound to.

            - `type: optional "azure"`

              default: azure

            - `subscription_id: string`

          - `Gcp object`

            Asserting party: the GCP project the organization is bound to.

            - `type: optional "gcp"`

              default: gcp

            - `project_number: string`

          - `Oidc object`

            Asserting party: a customer-registered OIDC federation issuer.

            - `type: optional "oidc"`

              default: oidc

            - `issuer: optional string or null`

              The federation issuer's URL. Null when the presented credential failed verification.

        - `ip_address: optional string or null`

        - `subject: optional string or null`

          The provider's verified identifier for the caller; its form depends on the provider.

        - `user_agent: optional string or null`

      - `AttestedDeviceActor object`

        An attested mobile device authenticated via Apple App Attest.

        - `type: optional "attested_device_actor"`

          default: attested_device_actor

        - `external_client_id: string`

        - `kid_hash: string`

        - `ip_address: optional string or null`

        - `user_agent: optional string or null`

    - `id: optional string`

      Unique identifier for the activity e.g. 'activity_abcd1234'

    - `created_at: optional string`

      When this activity occurred.

      format: date-time

    - `organization_id: optional string or null`

      Organization ID this activity is associated with

    - `organization_uuid: optional string or null`

      Organization UUID where the activity occurred. Null when the activity is not tied to an organization (for example, login and logout events or calls to the Compliance API).

  - `OrgJoinProposalDecided object`

    Approve or reject decision on a parent-org join proposal.

    - `type: optional "org_join_proposal_decided"`

      default: org_join_proposal_decided

    - `actor: APIActor or UserActor or UnauthenticatedUserActor or 9 more`

      - `APIActor object`

        - `type: optional "api_actor"`

          default: api_actor

        - `api_key_id: string`

        - `ip_address: string`

        - `user_agent: string`

      - `UserActor object`

        - `type: optional "user_actor"`

          default: user_actor

        - `email_address: string`

          format: email

        - `ip_address: string`

        - `user_agent: string`

        - `user_id: string`

      - `UnauthenticatedUserActor object`

        - `type: optional "unauthenticated_user_actor"`

          default: unauthenticated_user_actor

        - `ip_address: string`

        - `user_agent: string`

        - `unauthenticated_email_address: optional string or null`

          format: email

      - `AnthropicActor object`

        - `type: optional "anthropic_actor"`

          default: anthropic_actor

        - `email_address: optional string or null`

          format: email

      - `SystemActor object`

        Automated background processing performed by Anthropic systems, acting
        without a user or customer credential.

        - `type: optional "system_actor"`

          default: system_actor

        - `service: optional string or null`

          Name of the automated process that performed the action, when known.

      - `AgentActor object`

        An agent acting under its own identity rather than a user's.

        - `type: optional "agent_actor"`

          default: agent_actor

        - `agent_id: string`

          The agent's ID, such as "cagt_01HX...".

      - `AdminAPIKeyActor object`

        - `type: optional "admin_api_key_actor"`

          default: admin_api_key_actor

        - `admin_api_key_id: string`

        - `ip_address: string`

        - `user_agent: string`

      - `ServiceAccountActor object`

        - `type: optional "service_account_actor"`

          default: service_account_actor

        - `ip_address: string`

        - `service_account_id: string`

        - `user_agent: string`

      - `ScimDirectorySyncActor object`

        - `type: optional "scim_directory_sync_actor"`

          default: scim_directory_sync_actor

        - `directory_id: string`

        - `workos_event_id: string`

        - `idp_connection_type: optional string or null`

      - `FederatedIdentityActor object`

        A federated external workload authenticated via a verified OIDC token.

        Carries the verified issuer, subject, and audience claims from the
        presented JWT.

        - `type: optional "federated_identity_actor"`

          default: federated_identity_actor

        - `issuer: string`

        - `subject: string`

        - `audience: optional array of string`

        - `ip_address: optional string or null`

        - `user_agent: optional string or null`

      - `FederatedActor object`

        An external identity asserted by a trusted provider — a cloud-provider
        gateway or a customer-registered federation issuer — acting without an
        Anthropic-provisioned account or service account.

        - `type: optional "federated_actor"`

          default: federated_actor

        - `provider: Aws or Azure or Gcp or Oidc`

          - `Aws object`

            Asserting party: the AWS account the organization is bound to.

            - `type: optional "aws"`

              default: aws

            - `account_id: string`

            - `signed_principal: string`

              The AWS-signed ARN of the IAM principal that requested the token.

          - `Azure object`

            Asserting party: the Azure subscription the organization is bound to.

            - `type: optional "azure"`

              default: azure

            - `subscription_id: string`

          - `Gcp object`

            Asserting party: the GCP project the organization is bound to.

            - `type: optional "gcp"`

              default: gcp

            - `project_number: string`

          - `Oidc object`

            Asserting party: a customer-registered OIDC federation issuer.

            - `type: optional "oidc"`

              default: oidc

            - `issuer: optional string or null`

              The federation issuer's URL. Null when the presented credential failed verification.

        - `ip_address: optional string or null`

        - `subject: optional string or null`

          The provider's verified identifier for the caller; its form depends on the provider.

        - `user_agent: optional string or null`

      - `AttestedDeviceActor object`

        An attested mobile device authenticated via Apple App Attest.

        - `type: optional "attested_device_actor"`

          default: attested_device_actor

        - `external_client_id: string`

        - `kid_hash: string`

        - `ip_address: optional string or null`

        - `user_agent: optional string or null`

    - `approved: boolean`

    - `id: optional string`

      Unique identifier for the activity e.g. 'activity_abcd1234'

    - `created_at: optional string`

      When this activity occurred.

      format: date-time

    - `incoming_organization_uuid: optional string or null`

      The UUID of the organization proposed to join the parent organization. Not set on events recorded before this field existed.

    - `organization_id: optional string or null`

      Organization ID this activity is associated with

    - `organization_uuid: optional string or null`

      Organization UUID where the activity occurred. Null when the activity is not tied to an organization (for example, login and logout events or calls to the Compliance API).

    - `incoming_organization_id: optional string or null`

      **Deprecated**

      The organization proposed to join the parent organization, e.g. "org_01HX...". Not set on events recorded before this field existed. Deprecated: use incoming_organization_uuid instead.

  - `OrgJoinRequestApproved object`

    Admin approved a join request.

    - `type: optional "org_join_request_approved"`

      default: org_join_request_approved

    - `actor: APIActor or UserActor or UnauthenticatedUserActor or 9 more`

      - `APIActor object`

        - `type: optional "api_actor"`

          default: api_actor

        - `api_key_id: string`

        - `ip_address: string`

        - `user_agent: string`

      - `UserActor object`

        - `type: optional "user_actor"`

          default: user_actor

        - `email_address: string`

          format: email

        - `ip_address: string`

        - `user_agent: string`

        - `user_id: string`

      - `UnauthenticatedUserActor object`

        - `type: optional "unauthenticated_user_actor"`

          default: unauthenticated_user_actor

        - `ip_address: string`

        - `user_agent: string`

        - `unauthenticated_email_address: optional string or null`

          format: email

      - `AnthropicActor object`

        - `type: optional "anthropic_actor"`

          default: anthropic_actor

        - `email_address: optional string or null`

          format: email

      - `SystemActor object`

        Automated background processing performed by Anthropic systems, acting
        without a user or customer credential.

        - `type: optional "system_actor"`

          default: system_actor

        - `service: optional string or null`

          Name of the automated process that performed the action, when known.

      - `AgentActor object`

        An agent acting under its own identity rather than a user's.

        - `type: optional "agent_actor"`

          default: agent_actor

        - `agent_id: string`

          The agent's ID, such as "cagt_01HX...".

      - `AdminAPIKeyActor object`

        - `type: optional "admin_api_key_actor"`

          default: admin_api_key_actor

        - `admin_api_key_id: string`

        - `ip_address: string`

        - `user_agent: string`

      - `ServiceAccountActor object`

        - `type: optional "service_account_actor"`

          default: service_account_actor

        - `ip_address: string`

        - `service_account_id: string`

        - `user_agent: string`

      - `ScimDirectorySyncActor object`

        - `type: optional "scim_directory_sync_actor"`

          default: scim_directory_sync_actor

        - `directory_id: string`

        - `workos_event_id: string`

        - `idp_connection_type: optional string or null`

      - `FederatedIdentityActor object`

        A federated external workload authenticated via a verified OIDC token.

        Carries the verified issuer, subject, and audience claims from the
        presented JWT.

        - `type: optional "federated_identity_actor"`

          default: federated_identity_actor

        - `issuer: string`

        - `subject: string`

        - `audience: optional array of string`

        - `ip_address: optional string or null`

        - `user_agent: optional string or null`

      - `FederatedActor object`

        An external identity asserted by a trusted provider — a cloud-provider
        gateway or a customer-registered federation issuer — acting without an
        Anthropic-provisioned account or service account.

        - `type: optional "federated_actor"`

          default: federated_actor

        - `provider: Aws or Azure or Gcp or Oidc`

          - `Aws object`

            Asserting party: the AWS account the organization is bound to.

            - `type: optional "aws"`

              default: aws

            - `account_id: string`

            - `signed_principal: string`

              The AWS-signed ARN of the IAM principal that requested the token.

          - `Azure object`

            Asserting party: the Azure subscription the organization is bound to.

            - `type: optional "azure"`

              default: azure

            - `subscription_id: string`

          - `Gcp object`

            Asserting party: the GCP project the organization is bound to.

            - `type: optional "gcp"`

              default: gcp

            - `project_number: string`

          - `Oidc object`

            Asserting party: a customer-registered OIDC federation issuer.

            - `type: optional "oidc"`

              default: oidc

            - `issuer: optional string or null`

              The federation issuer's URL. Null when the presented credential failed verification.

        - `ip_address: optional string or null`

        - `subject: optional string or null`

          The provider's verified identifier for the caller; its form depends on the provider.

        - `user_agent: optional string or null`

      - `AttestedDeviceActor object`

        An attested mobile device authenticated via Apple App Attest.

        - `type: optional "attested_device_actor"`

          default: attested_device_actor

        - `external_client_id: string`

        - `kid_hash: string`

        - `ip_address: optional string or null`

        - `user_agent: optional string or null`

    - `id: optional string`

      Unique identifier for the activity e.g. 'activity_abcd1234'

    - `created_at: optional string`

      When this activity occurred.

      format: date-time

    - `organization_id: optional string or null`

      Organization ID this activity is associated with

    - `organization_uuid: optional string or null`

      Organization UUID where the activity occurred. Null when the activity is not tied to an organization (for example, login and logout events or calls to the Compliance API).

  - `OrgJoinRequestCreated object`

    User requested to join an organization.

    - `type: optional "org_join_request_created"`

      default: org_join_request_created

    - `actor: APIActor or UserActor or UnauthenticatedUserActor or 9 more`

      - `APIActor object`

        - `type: optional "api_actor"`

          default: api_actor

        - `api_key_id: string`

        - `ip_address: string`

        - `user_agent: string`

      - `UserActor object`

        - `type: optional "user_actor"`

          default: user_actor

        - `email_address: string`

          format: email

        - `ip_address: string`

        - `user_agent: string`

        - `user_id: string`

      - `UnauthenticatedUserActor object`

        - `type: optional "unauthenticated_user_actor"`

          default: unauthenticated_user_actor

        - `ip_address: string`

        - `user_agent: string`

        - `unauthenticated_email_address: optional string or null`

          format: email

      - `AnthropicActor object`

        - `type: optional "anthropic_actor"`

          default: anthropic_actor

        - `email_address: optional string or null`

          format: email

      - `SystemActor object`

        Automated background processing performed by Anthropic systems, acting
        without a user or customer credential.

        - `type: optional "system_actor"`

          default: system_actor

        - `service: optional string or null`

          Name of the automated process that performed the action, when known.

      - `AgentActor object`

        An agent acting under its own identity rather than a user's.

        - `type: optional "agent_actor"`

          default: agent_actor

        - `agent_id: string`

          The agent's ID, such as "cagt_01HX...".

      - `AdminAPIKeyActor object`

        - `type: optional "admin_api_key_actor"`

          default: admin_api_key_actor

        - `admin_api_key_id: string`

        - `ip_address: string`

        - `user_agent: string`

      - `ServiceAccountActor object`

        - `type: optional "service_account_actor"`

          default: service_account_actor

        - `ip_address: string`

        - `service_account_id: string`

        - `user_agent: string`

      - `ScimDirectorySyncActor object`

        - `type: optional "scim_directory_sync_actor"`

          default: scim_directory_sync_actor

        - `directory_id: string`

        - `workos_event_id: string`

        - `idp_connection_type: optional string or null`

      - `FederatedIdentityActor object`

        A federated external workload authenticated via a verified OIDC token.

        Carries the verified issuer, subject, and audience claims from the
        presented JWT.

        - `type: optional "federated_identity_actor"`

          default: federated_identity_actor

        - `issuer: string`

        - `subject: string`

        - `audience: optional array of string`

        - `ip_address: optional string or null`

        - `user_agent: optional string or null`

      - `FederatedActor object`

        An external identity asserted by a trusted provider — a cloud-provider
        gateway or a customer-registered federation issuer — acting without an
        Anthropic-provisioned account or service account.

        - `type: optional "federated_actor"`

          default: federated_actor

        - `provider: Aws or Azure or Gcp or Oidc`

          - `Aws object`

            Asserting party: the AWS account the organization is bound to.

            - `type: optional "aws"`

              default: aws

            - `account_id: string`

            - `signed_principal: string`

              The AWS-signed ARN of the IAM principal that requested the token.

          - `Azure object`

            Asserting party: the Azure subscription the organization is bound to.

            - `type: optional "azure"`

              default: azure

            - `subscription_id: string`

          - `Gcp object`

            Asserting party: the GCP project the organization is bound to.

            - `type: optional "gcp"`

              default: gcp

            - `project_number: string`

          - `Oidc object`

            Asserting party: a customer-registered OIDC federation issuer.

            - `type: optional "oidc"`

              default: oidc

            - `issuer: optional string or null`

              The federation issuer's URL. Null when the presented credential failed verification.

        - `ip_address: optional string or null`

        - `subject: optional string or null`

          The provider's verified identifier for the caller; its form depends on the provider.

        - `user_agent: optional string or null`

      - `AttestedDeviceActor object`

        An attested mobile device authenticated via Apple App Attest.

        - `type: optional "attested_device_actor"`

          default: attested_device_actor

        - `external_client_id: string`

        - `kid_hash: string`

        - `ip_address: optional string or null`

        - `user_agent: optional string or null`

    - `id: optional string`

      Unique identifier for the activity e.g. 'activity_abcd1234'

    - `created_at: optional string`

      When this activity occurred.

      format: date-time

    - `organization_id: optional string or null`

      Organization ID this activity is associated with

    - `organization_uuid: optional string or null`

      Organization UUID where the activity occurred. Null when the activity is not tied to an organization (for example, login and logout events or calls to the Compliance API).

  - `OrgJoinRequestDismissed object`

    Admin dismissed a join request.

    - `type: optional "org_join_request_dismissed"`

      default: org_join_request_dismissed

    - `actor: APIActor or UserActor or UnauthenticatedUserActor or 9 more`

      - `APIActor object`

        - `type: optional "api_actor"`

          default: api_actor

        - `api_key_id: string`

        - `ip_address: string`

        - `user_agent: string`

      - `UserActor object`

        - `type: optional "user_actor"`

          default: user_actor

        - `email_address: string`

          format: email

        - `ip_address: string`

        - `user_agent: string`

        - `user_id: string`

      - `UnauthenticatedUserActor object`

        - `type: optional "unauthenticated_user_actor"`

          default: unauthenticated_user_actor

        - `ip_address: string`

        - `user_agent: string`

        - `unauthenticated_email_address: optional string or null`

          format: email

      - `AnthropicActor object`

        - `type: optional "anthropic_actor"`

          default: anthropic_actor

        - `email_address: optional string or null`

          format: email

      - `SystemActor object`

        Automated background processing performed by Anthropic systems, acting
        without a user or customer credential.

        - `type: optional "system_actor"`

          default: system_actor

        - `service: optional string or null`

          Name of the automated process that performed the action, when known.

      - `AgentActor object`

        An agent acting under its own identity rather than a user's.

        - `type: optional "agent_actor"`

          default: agent_actor

        - `agent_id: string`

          The agent's ID, such as "cagt_01HX...".

      - `AdminAPIKeyActor object`

        - `type: optional "admin_api_key_actor"`

          default: admin_api_key_actor

        - `admin_api_key_id: string`

        - `ip_address: string`

        - `user_agent: string`

      - `ServiceAccountActor object`

        - `type: optional "service_account_actor"`

          default: service_account_actor

        - `ip_address: string`

        - `service_account_id: string`

        - `user_agent: string`

      - `ScimDirectorySyncActor object`

        - `type: optional "scim_directory_sync_actor"`

          default: scim_directory_sync_actor

        - `directory_id: string`

        - `workos_event_id: string`

        - `idp_connection_type: optional string or null`

      - `FederatedIdentityActor object`

        A federated external workload authenticated via a verified OIDC token.

        Carries the verified issuer, subject, and audience claims from the
        presented JWT.

        - `type: optional "federated_identity_actor"`

          default: federated_identity_actor

        - `issuer: string`

        - `subject: string`

        - `audience: optional array of string`

        - `ip_address: optional string or null`

        - `user_agent: optional string or null`

      - `FederatedActor object`

        An external identity asserted by a trusted provider — a cloud-provider
        gateway or a customer-registered federation issuer — acting without an
        Anthropic-provisioned account or service account.

        - `type: optional "federated_actor"`

          default: federated_actor

        - `provider: Aws or Azure or Gcp or Oidc`

          - `Aws object`

            Asserting party: the AWS account the organization is bound to.

            - `type: optional "aws"`

              default: aws

            - `account_id: string`

            - `signed_principal: string`

              The AWS-signed ARN of the IAM principal that requested the token.

          - `Azure object`

            Asserting party: the Azure subscription the organization is bound to.

            - `type: optional "azure"`

              default: azure

            - `subscription_id: string`

          - `Gcp object`

            Asserting party: the GCP project the organization is bound to.

            - `type: optional "gcp"`

              default: gcp

            - `project_number: string`

          - `Oidc object`

            Asserting party: a customer-registered OIDC federation issuer.

            - `type: optional "oidc"`

              default: oidc

            - `issuer: optional string or null`

              The federation issuer's URL. Null when the presented credential failed verification.

        - `ip_address: optional string or null`

        - `subject: optional string or null`

          The provider's verified identifier for the caller; its form depends on the provider.

        - `user_agent: optional string or null`

      - `AttestedDeviceActor object`

        An attested mobile device authenticated via Apple App Attest.

        - `type: optional "attested_device_actor"`

          default: attested_device_actor

        - `external_client_id: string`

        - `kid_hash: string`

        - `ip_address: optional string or null`

        - `user_agent: optional string or null`

    - `id: optional string`

      Unique identifier for the activity e.g. 'activity_abcd1234'

    - `created_at: optional string`

      When this activity occurred.

      format: date-time

    - `organization_id: optional string or null`

      Organization ID this activity is associated with

    - `organization_uuid: optional string or null`

      Organization UUID where the activity occurred. Null when the activity is not tied to an organization (for example, login and logout events or calls to the Compliance API).

  - `OrgJoinRequestInstantApproved object`

    Join request was instantly approved.

    - `type: optional "org_join_request_instant_approved"`

      default: org_join_request_instant_approved

    - `actor: APIActor or UserActor or UnauthenticatedUserActor or 9 more`

      - `APIActor object`

        - `type: optional "api_actor"`

          default: api_actor

        - `api_key_id: string`

        - `ip_address: string`

        - `user_agent: string`

      - `UserActor object`

        - `type: optional "user_actor"`

          default: user_actor

        - `email_address: string`

          format: email

        - `ip_address: string`

        - `user_agent: string`

        - `user_id: string`

      - `UnauthenticatedUserActor object`

        - `type: optional "unauthenticated_user_actor"`

          default: unauthenticated_user_actor

        - `ip_address: string`

        - `user_agent: string`

        - `unauthenticated_email_address: optional string or null`

          format: email

      - `AnthropicActor object`

        - `type: optional "anthropic_actor"`

          default: anthropic_actor

        - `email_address: optional string or null`

          format: email

      - `SystemActor object`

        Automated background processing performed by Anthropic systems, acting
        without a user or customer credential.

        - `type: optional "system_actor"`

          default: system_actor

        - `service: optional string or null`

          Name of the automated process that performed the action, when known.

      - `AgentActor object`

        An agent acting under its own identity rather than a user's.

        - `type: optional "agent_actor"`

          default: agent_actor

        - `agent_id: string`

          The agent's ID, such as "cagt_01HX...".

      - `AdminAPIKeyActor object`

        - `type: optional "admin_api_key_actor"`

          default: admin_api_key_actor

        - `admin_api_key_id: string`

        - `ip_address: string`

        - `user_agent: string`

      - `ServiceAccountActor object`

        - `type: optional "service_account_actor"`

          default: service_account_actor

        - `ip_address: string`

        - `service_account_id: string`

        - `user_agent: string`

      - `ScimDirectorySyncActor object`

        - `type: optional "scim_directory_sync_actor"`

          default: scim_directory_sync_actor

        - `directory_id: string`

        - `workos_event_id: string`

        - `idp_connection_type: optional string or null`

      - `FederatedIdentityActor object`

        A federated external workload authenticated via a verified OIDC token.

        Carries the verified issuer, subject, and audience claims from the
        presented JWT.

        - `type: optional "federated_identity_actor"`

          default: federated_identity_actor

        - `issuer: string`

        - `subject: string`

        - `audience: optional array of string`

        - `ip_address: optional string or null`

        - `user_agent: optional string or null`

      - `FederatedActor object`

        An external identity asserted by a trusted provider — a cloud-provider
        gateway or a customer-registered federation issuer — acting without an
        Anthropic-provisioned account or service account.

        - `type: optional "federated_actor"`

          default: federated_actor

        - `provider: Aws or Azure or Gcp or Oidc`

          - `Aws object`

            Asserting party: the AWS account the organization is bound to.

            - `type: optional "aws"`

              default: aws

            - `account_id: string`

            - `signed_principal: string`

              The AWS-signed ARN of the IAM principal that requested the token.

          - `Azure object`

            Asserting party: the Azure subscription the organization is bound to.

            - `type: optional "azure"`

              default: azure

            - `subscription_id: string`

          - `Gcp object`

            Asserting party: the GCP project the organization is bound to.

            - `type: optional "gcp"`

              default: gcp

            - `project_number: string`

          - `Oidc object`

            Asserting party: a customer-registered OIDC federation issuer.

            - `type: optional "oidc"`

              default: oidc

            - `issuer: optional string or null`

              The federation issuer's URL. Null when the presented credential failed verification.

        - `ip_address: optional string or null`

        - `subject: optional string or null`

          The provider's verified identifier for the caller; its form depends on the provider.

        - `user_agent: optional string or null`

      - `AttestedDeviceActor object`

        An attested mobile device authenticated via Apple App Attest.

        - `type: optional "attested_device_actor"`

          default: attested_device_actor

        - `external_client_id: string`

        - `kid_hash: string`

        - `ip_address: optional string or null`

        - `user_agent: optional string or null`

    - `id: optional string`

      Unique identifier for the activity e.g. 'activity_abcd1234'

    - `created_at: optional string`

      When this activity occurred.

      format: date-time

    - `organization_id: optional string or null`

      Organization ID this activity is associated with

    - `organization_uuid: optional string or null`

      Organization UUID where the activity occurred. Null when the activity is not tied to an organization (for example, login and logout events or calls to the Compliance API).

  - `OrgJoinRequestsBulkDismissed object`

    Admin bulk-dismissed join requests.

    - `type: optional "org_join_requests_bulk_dismissed"`

      default: org_join_requests_bulk_dismissed

    - `actor: APIActor or UserActor or UnauthenticatedUserActor or 9 more`

      - `APIActor object`

        - `type: optional "api_actor"`

          default: api_actor

        - `api_key_id: string`

        - `ip_address: string`

        - `user_agent: string`

      - `UserActor object`

        - `type: optional "user_actor"`

          default: user_actor

        - `email_address: string`

          format: email

        - `ip_address: string`

        - `user_agent: string`

        - `user_id: string`

      - `UnauthenticatedUserActor object`

        - `type: optional "unauthenticated_user_actor"`

          default: unauthenticated_user_actor

        - `ip_address: string`

        - `user_agent: string`

        - `unauthenticated_email_address: optional string or null`

          format: email

      - `AnthropicActor object`

        - `type: optional "anthropic_actor"`

          default: anthropic_actor

        - `email_address: optional string or null`

          format: email

      - `SystemActor object`

        Automated background processing performed by Anthropic systems, acting
        without a user or customer credential.

        - `type: optional "system_actor"`

          default: system_actor

        - `service: optional string or null`

          Name of the automated process that performed the action, when known.

      - `AgentActor object`

        An agent acting under its own identity rather than a user's.

        - `type: optional "agent_actor"`

          default: agent_actor

        - `agent_id: string`

          The agent's ID, such as "cagt_01HX...".

      - `AdminAPIKeyActor object`

        - `type: optional "admin_api_key_actor"`

          default: admin_api_key_actor

        - `admin_api_key_id: string`

        - `ip_address: string`

        - `user_agent: string`

      - `ServiceAccountActor object`

        - `type: optional "service_account_actor"`

          default: service_account_actor

        - `ip_address: string`

        - `service_account_id: string`

        - `user_agent: string`

      - `ScimDirectorySyncActor object`

        - `type: optional "scim_directory_sync_actor"`

          default: scim_directory_sync_actor

        - `directory_id: string`

        - `workos_event_id: string`

        - `idp_connection_type: optional string or null`

      - `FederatedIdentityActor object`

        A federated external workload authenticated via a verified OIDC token.

        Carries the verified issuer, subject, and audience claims from the
        presented JWT.

        - `type: optional "federated_identity_actor"`

          default: federated_identity_actor

        - `issuer: string`

        - `subject: string`

        - `audience: optional array of string`

        - `ip_address: optional string or null`

        - `user_agent: optional string or null`

      - `FederatedActor object`

        An external identity asserted by a trusted provider — a cloud-provider
        gateway or a customer-registered federation issuer — acting without an
        Anthropic-provisioned account or service account.

        - `type: optional "federated_actor"`

          default: federated_actor

        - `provider: Aws or Azure or Gcp or Oidc`

          - `Aws object`

            Asserting party: the AWS account the organization is bound to.

            - `type: optional "aws"`

              default: aws

            - `account_id: string`

            - `signed_principal: string`

              The AWS-signed ARN of the IAM principal that requested the token.

          - `Azure object`

            Asserting party: the Azure subscription the organization is bound to.

            - `type: optional "azure"`

              default: azure

            - `subscription_id: string`

          - `Gcp object`

            Asserting party: the GCP project the organization is bound to.

            - `type: optional "gcp"`

              default: gcp

            - `project_number: string`

          - `Oidc object`

            Asserting party: a customer-registered OIDC federation issuer.

            - `type: optional "oidc"`

              default: oidc

            - `issuer: optional string or null`

              The federation issuer's URL. Null when the presented credential failed verification.

        - `ip_address: optional string or null`

        - `subject: optional string or null`

          The provider's verified identifier for the caller; its form depends on the provider.

        - `user_agent: optional string or null`

      - `AttestedDeviceActor object`

        An attested mobile device authenticated via Apple App Attest.

        - `type: optional "attested_device_actor"`

          default: attested_device_actor

        - `external_client_id: string`

        - `kid_hash: string`

        - `ip_address: optional string or null`

        - `user_agent: optional string or null`

    - `id: optional string`

      Unique identifier for the activity e.g. 'activity_abcd1234'

    - `created_at: optional string`

      When this activity occurred.

      format: date-time

    - `organization_id: optional string or null`

      Organization ID this activity is associated with

    - `organization_uuid: optional string or null`

      Organization UUID where the activity occurred. Null when the activity is not tied to an organization (for example, login and logout events or calls to the Compliance API).

  - `OrgLibrarySubmissionCreated object`

    A member submitted one of their own skills or plugins for publication into the organization library.

    - `type: optional "org_library_submission_created"`

      default: org_library_submission_created

    - `actor: APIActor or UserActor or UnauthenticatedUserActor or 9 more`

      - `APIActor object`

        - `type: optional "api_actor"`

          default: api_actor

        - `api_key_id: string`

        - `ip_address: string`

        - `user_agent: string`

      - `UserActor object`

        - `type: optional "user_actor"`

          default: user_actor

        - `email_address: string`

          format: email

        - `ip_address: string`

        - `user_agent: string`

        - `user_id: string`

      - `UnauthenticatedUserActor object`

        - `type: optional "unauthenticated_user_actor"`

          default: unauthenticated_user_actor

        - `ip_address: string`

        - `user_agent: string`

        - `unauthenticated_email_address: optional string or null`

          format: email

      - `AnthropicActor object`

        - `type: optional "anthropic_actor"`

          default: anthropic_actor

        - `email_address: optional string or null`

          format: email

      - `SystemActor object`

        Automated background processing performed by Anthropic systems, acting
        without a user or customer credential.

        - `type: optional "system_actor"`

          default: system_actor

        - `service: optional string or null`

          Name of the automated process that performed the action, when known.

      - `AgentActor object`

        An agent acting under its own identity rather than a user's.

        - `type: optional "agent_actor"`

          default: agent_actor

        - `agent_id: string`

          The agent's ID, such as "cagt_01HX...".

      - `AdminAPIKeyActor object`

        - `type: optional "admin_api_key_actor"`

          default: admin_api_key_actor

        - `admin_api_key_id: string`

        - `ip_address: string`

        - `user_agent: string`

      - `ServiceAccountActor object`

        - `type: optional "service_account_actor"`

          default: service_account_actor

        - `ip_address: string`

        - `service_account_id: string`

        - `user_agent: string`

      - `ScimDirectorySyncActor object`

        - `type: optional "scim_directory_sync_actor"`

          default: scim_directory_sync_actor

        - `directory_id: string`

        - `workos_event_id: string`

        - `idp_connection_type: optional string or null`

      - `FederatedIdentityActor object`

        A federated external workload authenticated via a verified OIDC token.

        Carries the verified issuer, subject, and audience claims from the
        presented JWT.

        - `type: optional "federated_identity_actor"`

          default: federated_identity_actor

        - `issuer: string`

        - `subject: string`

        - `audience: optional array of string`

        - `ip_address: optional string or null`

        - `user_agent: optional string or null`

      - `FederatedActor object`

        An external identity asserted by a trusted provider — a cloud-provider
        gateway or a customer-registered federation issuer — acting without an
        Anthropic-provisioned account or service account.

        - `type: optional "federated_actor"`

          default: federated_actor

        - `provider: Aws or Azure or Gcp or Oidc`

          - `Aws object`

            Asserting party: the AWS account the organization is bound to.

            - `type: optional "aws"`

              default: aws

            - `account_id: string`

            - `signed_principal: string`

              The AWS-signed ARN of the IAM principal that requested the token.

          - `Azure object`

            Asserting party: the Azure subscription the organization is bound to.

            - `type: optional "azure"`

              default: azure

            - `subscription_id: string`

          - `Gcp object`

            Asserting party: the GCP project the organization is bound to.

            - `type: optional "gcp"`

              default: gcp

            - `project_number: string`

          - `Oidc object`

            Asserting party: a customer-registered OIDC federation issuer.

            - `type: optional "oidc"`

              default: oidc

            - `issuer: optional string or null`

              The federation issuer's URL. Null when the presented credential failed verification.

        - `ip_address: optional string or null`

        - `subject: optional string or null`

          The provider's verified identifier for the caller; its form depends on the provider.

        - `user_agent: optional string or null`

      - `AttestedDeviceActor object`

        An attested mobile device authenticated via Apple App Attest.

        - `type: optional "attested_device_actor"`

          default: attested_device_actor

        - `external_client_id: string`

        - `kid_hash: string`

        - `ip_address: optional string or null`

        - `user_agent: optional string or null`

    - `library_submission_id: string`

      The submission.

    - `publish_policy: "off" or "open" or "review" or "unspecified"`

      The organization's Publishing setting when the submission was made: "review" (Requires review) or "open" (Open). Any decision, and whether a reviewer made it, is recorded as org_library_submission_resolved with the same library_submission_id.

      - `"off"`

      - `"open"`

      - `"review"`

      - `"unspecified"`

    - `source_kind: "plugin" or "skill" or "unspecified"`

      Whether the item was submitted as a skill or as a plugin.

      - `"plugin"`

      - `"skill"`

      - `"unspecified"`

    - `source_plugin_id: string`

      The member's own skill or plugin that was submitted.

    - `source_plugin_version_id: string`

      The exact version that was submitted.

    - `id: optional string`

      Unique identifier for the activity e.g. 'activity_abcd1234'

    - `created_at: optional string`

      When this activity occurred.

      format: date-time

    - `organization_id: optional string or null`

      Organization ID this activity is associated with

    - `organization_uuid: optional string or null`

      Organization UUID where the activity occurred. Null when the activity is not tied to an organization (for example, login and logout events or calls to the Compliance API).

    - `updates_published_plugin_id: optional string or null`

      The existing library entry this submission proposes to update; unset for a new entry.

  - `OrgLibrarySubmissionResolved object`

    A member's submission of a skill or plugin to the organization library was accepted or denied, or an accepted one finished publishing.

    - `type: optional "org_library_submission_resolved"`

      default: org_library_submission_resolved

    - `actor: APIActor or UserActor or UnauthenticatedUserActor or 9 more`

      - `APIActor object`

        - `type: optional "api_actor"`

          default: api_actor

        - `api_key_id: string`

        - `ip_address: string`

        - `user_agent: string`

      - `UserActor object`

        - `type: optional "user_actor"`

          default: user_actor

        - `email_address: string`

          format: email

        - `ip_address: string`

        - `user_agent: string`

        - `user_id: string`

      - `UnauthenticatedUserActor object`

        - `type: optional "unauthenticated_user_actor"`

          default: unauthenticated_user_actor

        - `ip_address: string`

        - `user_agent: string`

        - `unauthenticated_email_address: optional string or null`

          format: email

      - `AnthropicActor object`

        - `type: optional "anthropic_actor"`

          default: anthropic_actor

        - `email_address: optional string or null`

          format: email

      - `SystemActor object`

        Automated background processing performed by Anthropic systems, acting
        without a user or customer credential.

        - `type: optional "system_actor"`

          default: system_actor

        - `service: optional string or null`

          Name of the automated process that performed the action, when known.

      - `AgentActor object`

        An agent acting under its own identity rather than a user's.

        - `type: optional "agent_actor"`

          default: agent_actor

        - `agent_id: string`

          The agent's ID, such as "cagt_01HX...".

      - `AdminAPIKeyActor object`

        - `type: optional "admin_api_key_actor"`

          default: admin_api_key_actor

        - `admin_api_key_id: string`

        - `ip_address: string`

        - `user_agent: string`

      - `ServiceAccountActor object`

        - `type: optional "service_account_actor"`

          default: service_account_actor

        - `ip_address: string`

        - `service_account_id: string`

        - `user_agent: string`

      - `ScimDirectorySyncActor object`

        - `type: optional "scim_directory_sync_actor"`

          default: scim_directory_sync_actor

        - `directory_id: string`

        - `workos_event_id: string`

        - `idp_connection_type: optional string or null`

      - `FederatedIdentityActor object`

        A federated external workload authenticated via a verified OIDC token.

        Carries the verified issuer, subject, and audience claims from the
        presented JWT.

        - `type: optional "federated_identity_actor"`

          default: federated_identity_actor

        - `issuer: string`

        - `subject: string`

        - `audience: optional array of string`

        - `ip_address: optional string or null`

        - `user_agent: optional string or null`

      - `FederatedActor object`

        An external identity asserted by a trusted provider — a cloud-provider
        gateway or a customer-registered federation issuer — acting without an
        Anthropic-provisioned account or service account.

        - `type: optional "federated_actor"`

          default: federated_actor

        - `provider: Aws or Azure or Gcp or Oidc`

          - `Aws object`

            Asserting party: the AWS account the organization is bound to.

            - `type: optional "aws"`

              default: aws

            - `account_id: string`

            - `signed_principal: string`

              The AWS-signed ARN of the IAM principal that requested the token.

          - `Azure object`

            Asserting party: the Azure subscription the organization is bound to.

            - `type: optional "azure"`

              default: azure

            - `subscription_id: string`

          - `Gcp object`

            Asserting party: the GCP project the organization is bound to.

            - `type: optional "gcp"`

              default: gcp

            - `project_number: string`

          - `Oidc object`

            Asserting party: a customer-registered OIDC federation issuer.

            - `type: optional "oidc"`

              default: oidc

            - `issuer: optional string or null`

              The federation issuer's URL. Null when the presented credential failed verification.

        - `ip_address: optional string or null`

        - `subject: optional string or null`

          The provider's verified identifier for the caller; its form depends on the provider.

        - `user_agent: optional string or null`

      - `AttestedDeviceActor object`

        An attested mobile device authenticated via Apple App Attest.

        - `type: optional "attested_device_actor"`

          default: attested_device_actor

        - `external_client_id: string`

        - `kid_hash: string`

        - `ip_address: optional string or null`

        - `user_agent: optional string or null`

    - `audience: "groups" or "organization" or "unspecified"`

      Who can see the published entry: the whole organization, or only the groups in installation_preference_group_ids. Unspecified on a denial, and on an accepted update to an existing library entry that kept that entry's audience.

      - `"groups"`

      - `"organization"`

      - `"unspecified"`

    - `content_hash: string`

      SHA-256 digest (hex) of the submitted version's archive, as submitted. Set only on a record whose publish_completed is true, and may be empty even there. A digest of the content, never the content itself.

    - `decision: "accepted" or "denied" or "unspecified"`

      Whether the submission was accepted into the library or denied.

      - `"accepted"`

      - `"denied"`

      - `"unspecified"`

    - `destination_marketplace_id: string`

      The marketplace the submission was accepted into. Empty on a denial.

    - `publish_completed: boolean`

      Whether publication had completed when this record was written. If it completed with the acceptance, there is one accepted record and this is true. Otherwise this is false, and if publication completes later, a second accepted record with the same library_submission_id follows with this set to true.

    - `published_plugin_version_id: string`

      The published version. Empty when publish_completed is false.

    - `source_plugin_id: string`

      The member's own skill or plugin that was submitted.

    - `source_plugin_version_id: string`

      The exact version that was decided on.

    - `id: optional string`

      Unique identifier for the activity e.g. 'activity_abcd1234'

    - `attestations: optional array of object`

      Legal attestations given with the decision, such as "safe_for_phi"; empty when none were given, and on a second accepted record.

      - `type: string`

        Attestation type, such as "safe_for_phi" (acceptance of the HIPAA notice shown for the change).

      - `content_hash: string`

        Digest of the legal text that was accepted, identifying its version, as the actor's client reported it (not verified against a known document).

    - `created_at: optional string`

      When this activity occurred.

      format: date-time

    - `installation_preference: optional string or null`

      The installation preference the submission was accepted with: "available", "auto_install" or "required". Unset on a denial, and when an update to an existing library entry was accepted without one.

    - `installation_preference_group_ids: optional array of string`

      The groups chosen to receive the accepted entry at its installation_preference; when audience is "groups" they are the only members who can see it. Empty on a denial and when no groups were chosen.

    - `library_submission_id: optional string or null`

      The submission that was decided on.

    - `organization_id: optional string or null`

      Organization ID this activity is associated with

    - `organization_uuid: optional string or null`

      Organization UUID where the activity occurred. Null when the activity is not tied to an organization (for example, login and logout events or calls to the Compliance API).

    - `publish_policy: optional "off" or "open" or "review" or "unspecified" or null`

      How this submission was resolved, whatever the organization's setting: "review" when a library reviewer accepted or denied it, "open" when it was accepted on submission with no reviewer.

      - `"off"`

      - `"open"`

      - `"review"`

      - `"unspecified"`

    - `reviewed_by_user_id: optional string or null`

      The library reviewer who made the decision; unset when the submission was accepted without review (publish_policy "open"), or if the reviewer's account had been deleted when this record was written.

    - `submitted_by_user_id: optional string or null`

      The member who made the submission.

  - `OrgLibrarySubmissionWithdrawn object`

    A pending submission to the organization library was withdrawn before any reviewer decided on it.

    - `type: optional "org_library_submission_withdrawn"`

      default: org_library_submission_withdrawn

    - `actor: APIActor or UserActor or UnauthenticatedUserActor or 9 more`

      - `APIActor object`

        - `type: optional "api_actor"`

          default: api_actor

        - `api_key_id: string`

        - `ip_address: string`

        - `user_agent: string`

      - `UserActor object`

        - `type: optional "user_actor"`

          default: user_actor

        - `email_address: string`

          format: email

        - `ip_address: string`

        - `user_agent: string`

        - `user_id: string`

      - `UnauthenticatedUserActor object`

        - `type: optional "unauthenticated_user_actor"`

          default: unauthenticated_user_actor

        - `ip_address: string`

        - `user_agent: string`

        - `unauthenticated_email_address: optional string or null`

          format: email

      - `AnthropicActor object`

        - `type: optional "anthropic_actor"`

          default: anthropic_actor

        - `email_address: optional string or null`

          format: email

      - `SystemActor object`

        Automated background processing performed by Anthropic systems, acting
        without a user or customer credential.

        - `type: optional "system_actor"`

          default: system_actor

        - `service: optional string or null`

          Name of the automated process that performed the action, when known.

      - `AgentActor object`

        An agent acting under its own identity rather than a user's.

        - `type: optional "agent_actor"`

          default: agent_actor

        - `agent_id: string`

          The agent's ID, such as "cagt_01HX...".

      - `AdminAPIKeyActor object`

        - `type: optional "admin_api_key_actor"`

          default: admin_api_key_actor

        - `admin_api_key_id: string`

        - `ip_address: string`

        - `user_agent: string`

      - `ServiceAccountActor object`

        - `type: optional "service_account_actor"`

          default: service_account_actor

        - `ip_address: string`

        - `service_account_id: string`

        - `user_agent: string`

      - `ScimDirectorySyncActor object`

        - `type: optional "scim_directory_sync_actor"`

          default: scim_directory_sync_actor

        - `directory_id: string`

        - `workos_event_id: string`

        - `idp_connection_type: optional string or null`

      - `FederatedIdentityActor object`

        A federated external workload authenticated via a verified OIDC token.

        Carries the verified issuer, subject, and audience claims from the
        presented JWT.

        - `type: optional "federated_identity_actor"`

          default: federated_identity_actor

        - `issuer: string`

        - `subject: string`

        - `audience: optional array of string`

        - `ip_address: optional string or null`

        - `user_agent: optional string or null`

      - `FederatedActor object`

        An external identity asserted by a trusted provider — a cloud-provider
        gateway or a customer-registered federation issuer — acting without an
        Anthropic-provisioned account or service account.

        - `type: optional "federated_actor"`

          default: federated_actor

        - `provider: Aws or Azure or Gcp or Oidc`

          - `Aws object`

            Asserting party: the AWS account the organization is bound to.

            - `type: optional "aws"`

              default: aws

            - `account_id: string`

            - `signed_principal: string`

              The AWS-signed ARN of the IAM principal that requested the token.

          - `Azure object`

            Asserting party: the Azure subscription the organization is bound to.

            - `type: optional "azure"`

              default: azure

            - `subscription_id: string`

          - `Gcp object`

            Asserting party: the GCP project the organization is bound to.

            - `type: optional "gcp"`

              default: gcp

            - `project_number: string`

          - `Oidc object`

            Asserting party: a customer-registered OIDC federation issuer.

            - `type: optional "oidc"`

              default: oidc

            - `issuer: optional string or null`

              The federation issuer's URL. Null when the presented credential failed verification.

        - `ip_address: optional string or null`

        - `subject: optional string or null`

          The provider's verified identifier for the caller; its form depends on the provider.

        - `user_agent: optional string or null`

      - `AttestedDeviceActor object`

        An attested mobile device authenticated via Apple App Attest.

        - `type: optional "attested_device_actor"`

          default: attested_device_actor

        - `external_client_id: string`

        - `kid_hash: string`

        - `ip_address: optional string or null`

        - `user_agent: optional string or null`

    - `library_submission_id: string`

      The submission.

    - `reason: "requester" or "source_removed" or "unspecified"`

      Why the submission was withdrawn.

      - `"requester"`

      - `"source_removed"`

      - `"unspecified"`

    - `source_kind: "plugin" or "skill" or "unspecified"`

      Whether the withdrawn item had been submitted as a skill or as a plugin.

      - `"plugin"`

      - `"skill"`

      - `"unspecified"`

    - `source_plugin_id: string`

      The member's own skill or plugin that had been submitted.

    - `source_plugin_version_id: string`

      The version that had been submitted.

    - `id: optional string`

      Unique identifier for the activity e.g. 'activity_abcd1234'

    - `created_at: optional string`

      When this activity occurred.

      format: date-time

    - `organization_id: optional string or null`

      Organization ID this activity is associated with

    - `organization_uuid: optional string or null`

      Organization UUID where the activity occurred. Null when the activity is not tied to an organization (for example, login and logout events or calls to the Compliance API).

  - `OrgMagicLinkSecondFactorToggled object`

    Organization magic link second factor was toggled.

    - `type: optional "org_magic_link_second_factor_toggled"`

      default: org_magic_link_second_factor_toggled

    - `actor: APIActor or UserActor or UnauthenticatedUserActor or 9 more`

      - `APIActor object`

        - `type: optional "api_actor"`

          default: api_actor

        - `api_key_id: string`

        - `ip_address: string`

        - `user_agent: string`

      - `UserActor object`

        - `type: optional "user_actor"`

          default: user_actor

        - `email_address: string`

          format: email

        - `ip_address: string`

        - `user_agent: string`

        - `user_id: string`

      - `UnauthenticatedUserActor object`

        - `type: optional "unauthenticated_user_actor"`

          default: unauthenticated_user_actor

        - `ip_address: string`

        - `user_agent: string`

        - `unauthenticated_email_address: optional string or null`

          format: email

      - `AnthropicActor object`

        - `type: optional "anthropic_actor"`

          default: anthropic_actor

        - `email_address: optional string or null`

          format: email

      - `SystemActor object`

        Automated background processing performed by Anthropic systems, acting
        without a user or customer credential.

        - `type: optional "system_actor"`

          default: system_actor

        - `service: optional string or null`

          Name of the automated process that performed the action, when known.

      - `AgentActor object`

        An agent acting under its own identity rather than a user's.

        - `type: optional "agent_actor"`

          default: agent_actor

        - `agent_id: string`

          The agent's ID, such as "cagt_01HX...".

      - `AdminAPIKeyActor object`

        - `type: optional "admin_api_key_actor"`

          default: admin_api_key_actor

        - `admin_api_key_id: string`

        - `ip_address: string`

        - `user_agent: string`

      - `ServiceAccountActor object`

        - `type: optional "service_account_actor"`

          default: service_account_actor

        - `ip_address: string`

        - `service_account_id: string`

        - `user_agent: string`

      - `ScimDirectorySyncActor object`

        - `type: optional "scim_directory_sync_actor"`

          default: scim_directory_sync_actor

        - `directory_id: string`

        - `workos_event_id: string`

        - `idp_connection_type: optional string or null`

      - `FederatedIdentityActor object`

        A federated external workload authenticated via a verified OIDC token.

        Carries the verified issuer, subject, and audience claims from the
        presented JWT.

        - `type: optional "federated_identity_actor"`

          default: federated_identity_actor

        - `issuer: string`

        - `subject: string`

        - `audience: optional array of string`

        - `ip_address: optional string or null`

        - `user_agent: optional string or null`

      - `FederatedActor object`

        An external identity asserted by a trusted provider — a cloud-provider
        gateway or a customer-registered federation issuer — acting without an
        Anthropic-provisioned account or service account.

        - `type: optional "federated_actor"`

          default: federated_actor

        - `provider: Aws or Azure or Gcp or Oidc`

          - `Aws object`

            Asserting party: the AWS account the organization is bound to.

            - `type: optional "aws"`

              default: aws

            - `account_id: string`

            - `signed_principal: string`

              The AWS-signed ARN of the IAM principal that requested the token.

          - `Azure object`

            Asserting party: the Azure subscription the organization is bound to.

            - `type: optional "azure"`

              default: azure

            - `subscription_id: string`

          - `Gcp object`

            Asserting party: the GCP project the organization is bound to.

            - `type: optional "gcp"`

              default: gcp

            - `project_number: string`

          - `Oidc object`

            Asserting party: a customer-registered OIDC federation issuer.

            - `type: optional "oidc"`

              default: oidc

            - `issuer: optional string or null`

              The federation issuer's URL. Null when the presented credential failed verification.

        - `ip_address: optional string or null`

        - `subject: optional string or null`

          The provider's verified identifier for the caller; its form depends on the provider.

        - `user_agent: optional string or null`

      - `AttestedDeviceActor object`

        An attested mobile device authenticated via Apple App Attest.

        - `type: optional "attested_device_actor"`

          default: attested_device_actor

        - `external_client_id: string`

        - `kid_hash: string`

        - `ip_address: optional string or null`

        - `user_agent: optional string or null`

    - `enabled: boolean`

      Whether members signing in with SSO must also complete a magic link as a second factor, after this change.

    - `id: optional string`

      Unique identifier for the activity e.g. 'activity_abcd1234'

    - `created_at: optional string`

      When this activity occurred.

      format: date-time

    - `organization_id: optional string or null`

      Organization ID this activity is associated with

    - `organization_uuid: optional string or null`

      Organization UUID where the activity occurred. Null when the activity is not tied to an organization (for example, login and logout events or calls to the Compliance API).

  - `OrgMemberAvatarRemoved object`

    An administrator removed another member's profile picture.

    - `type: optional "org_member_avatar_removed"`

      default: org_member_avatar_removed

    - `actor: APIActor or UserActor or UnauthenticatedUserActor or 9 more`

      - `APIActor object`

        - `type: optional "api_actor"`

          default: api_actor

        - `api_key_id: string`

        - `ip_address: string`

        - `user_agent: string`

      - `UserActor object`

        - `type: optional "user_actor"`

          default: user_actor

        - `email_address: string`

          format: email

        - `ip_address: string`

        - `user_agent: string`

        - `user_id: string`

      - `UnauthenticatedUserActor object`

        - `type: optional "unauthenticated_user_actor"`

          default: unauthenticated_user_actor

        - `ip_address: string`

        - `user_agent: string`

        - `unauthenticated_email_address: optional string or null`

          format: email

      - `AnthropicActor object`

        - `type: optional "anthropic_actor"`

          default: anthropic_actor

        - `email_address: optional string or null`

          format: email

      - `SystemActor object`

        Automated background processing performed by Anthropic systems, acting
        without a user or customer credential.

        - `type: optional "system_actor"`

          default: system_actor

        - `service: optional string or null`

          Name of the automated process that performed the action, when known.

      - `AgentActor object`

        An agent acting under its own identity rather than a user's.

        - `type: optional "agent_actor"`

          default: agent_actor

        - `agent_id: string`

          The agent's ID, such as "cagt_01HX...".

      - `AdminAPIKeyActor object`

        - `type: optional "admin_api_key_actor"`

          default: admin_api_key_actor

        - `admin_api_key_id: string`

        - `ip_address: string`

        - `user_agent: string`

      - `ServiceAccountActor object`

        - `type: optional "service_account_actor"`

          default: service_account_actor

        - `ip_address: string`

        - `service_account_id: string`

        - `user_agent: string`

      - `ScimDirectorySyncActor object`

        - `type: optional "scim_directory_sync_actor"`

          default: scim_directory_sync_actor

        - `directory_id: string`

        - `workos_event_id: string`

        - `idp_connection_type: optional string or null`

      - `FederatedIdentityActor object`

        A federated external workload authenticated via a verified OIDC token.

        Carries the verified issuer, subject, and audience claims from the
        presented JWT.

        - `type: optional "federated_identity_actor"`

          default: federated_identity_actor

        - `issuer: string`

        - `subject: string`

        - `audience: optional array of string`

        - `ip_address: optional string or null`

        - `user_agent: optional string or null`

      - `FederatedActor object`

        An external identity asserted by a trusted provider — a cloud-provider
        gateway or a customer-registered federation issuer — acting without an
        Anthropic-provisioned account or service account.

        - `type: optional "federated_actor"`

          default: federated_actor

        - `provider: Aws or Azure or Gcp or Oidc`

          - `Aws object`

            Asserting party: the AWS account the organization is bound to.

            - `type: optional "aws"`

              default: aws

            - `account_id: string`

            - `signed_principal: string`

              The AWS-signed ARN of the IAM principal that requested the token.

          - `Azure object`

            Asserting party: the Azure subscription the organization is bound to.

            - `type: optional "azure"`

              default: azure

            - `subscription_id: string`

          - `Gcp object`

            Asserting party: the GCP project the organization is bound to.

            - `type: optional "gcp"`

              default: gcp

            - `project_number: string`

          - `Oidc object`

            Asserting party: a customer-registered OIDC federation issuer.

            - `type: optional "oidc"`

              default: oidc

            - `issuer: optional string or null`

              The federation issuer's URL. Null when the presented credential failed verification.

        - `ip_address: optional string or null`

        - `subject: optional string or null`

          The provider's verified identifier for the caller; its form depends on the provider.

        - `user_agent: optional string or null`

      - `AttestedDeviceActor object`

        An attested mobile device authenticated via Apple App Attest.

        - `type: optional "attested_device_actor"`

          default: attested_device_actor

        - `external_client_id: string`

        - `kid_hash: string`

        - `ip_address: optional string or null`

        - `user_agent: optional string or null`

    - `user_id: string`

      Tagged ID of the member whose profile picture was removed.

    - `id: optional string`

      Unique identifier for the activity e.g. 'activity_abcd1234'

    - `created_at: optional string`

      When this activity occurred.

      format: date-time

    - `organization_id: optional string or null`

      Organization ID this activity is associated with

    - `organization_uuid: optional string or null`

      Organization UUID where the activity occurred. Null when the activity is not tied to an organization (for example, login and logout events or calls to the Compliance API).

  - `OrgMemberInvitesDisabled object`

    Admin disabled member invites for the organization.

    - `type: optional "org_member_invites_disabled"`

      default: org_member_invites_disabled

    - `actor: APIActor or UserActor or UnauthenticatedUserActor or 9 more`

      - `APIActor object`

        - `type: optional "api_actor"`

          default: api_actor

        - `api_key_id: string`

        - `ip_address: string`

        - `user_agent: string`

      - `UserActor object`

        - `type: optional "user_actor"`

          default: user_actor

        - `email_address: string`

          format: email

        - `ip_address: string`

        - `user_agent: string`

        - `user_id: string`

      - `UnauthenticatedUserActor object`

        - `type: optional "unauthenticated_user_actor"`

          default: unauthenticated_user_actor

        - `ip_address: string`

        - `user_agent: string`

        - `unauthenticated_email_address: optional string or null`

          format: email

      - `AnthropicActor object`

        - `type: optional "anthropic_actor"`

          default: anthropic_actor

        - `email_address: optional string or null`

          format: email

      - `SystemActor object`

        Automated background processing performed by Anthropic systems, acting
        without a user or customer credential.

        - `type: optional "system_actor"`

          default: system_actor

        - `service: optional string or null`

          Name of the automated process that performed the action, when known.

      - `AgentActor object`

        An agent acting under its own identity rather than a user's.

        - `type: optional "agent_actor"`

          default: agent_actor

        - `agent_id: string`

          The agent's ID, such as "cagt_01HX...".

      - `AdminAPIKeyActor object`

        - `type: optional "admin_api_key_actor"`

          default: admin_api_key_actor

        - `admin_api_key_id: string`

        - `ip_address: string`

        - `user_agent: string`

      - `ServiceAccountActor object`

        - `type: optional "service_account_actor"`

          default: service_account_actor

        - `ip_address: string`

        - `service_account_id: string`

        - `user_agent: string`

      - `ScimDirectorySyncActor object`

        - `type: optional "scim_directory_sync_actor"`

          default: scim_directory_sync_actor

        - `directory_id: string`

        - `workos_event_id: string`

        - `idp_connection_type: optional string or null`

      - `FederatedIdentityActor object`

        A federated external workload authenticated via a verified OIDC token.

        Carries the verified issuer, subject, and audience claims from the
        presented JWT.

        - `type: optional "federated_identity_actor"`

          default: federated_identity_actor

        - `issuer: string`

        - `subject: string`

        - `audience: optional array of string`

        - `ip_address: optional string or null`

        - `user_agent: optional string or null`

      - `FederatedActor object`

        An external identity asserted by a trusted provider — a cloud-provider
        gateway or a customer-registered federation issuer — acting without an
        Anthropic-provisioned account or service account.

        - `type: optional "federated_actor"`

          default: federated_actor

        - `provider: Aws or Azure or Gcp or Oidc`

          - `Aws object`

            Asserting party: the AWS account the organization is bound to.

            - `type: optional "aws"`

              default: aws

            - `account_id: string`

            - `signed_principal: string`

              The AWS-signed ARN of the IAM principal that requested the token.

          - `Azure object`

            Asserting party: the Azure subscription the organization is bound to.

            - `type: optional "azure"`

              default: azure

            - `subscription_id: string`

          - `Gcp object`

            Asserting party: the GCP project the organization is bound to.

            - `type: optional "gcp"`

              default: gcp

            - `project_number: string`

          - `Oidc object`

            Asserting party: a customer-registered OIDC federation issuer.

            - `type: optional "oidc"`

              default: oidc

            - `issuer: optional string or null`

              The federation issuer's URL. Null when the presented credential failed verification.

        - `ip_address: optional string or null`

        - `subject: optional string or null`

          The provider's verified identifier for the caller; its form depends on the provider.

        - `user_agent: optional string or null`

      - `AttestedDeviceActor object`

        An attested mobile device authenticated via Apple App Attest.

        - `type: optional "attested_device_actor"`

          default: attested_device_actor

        - `external_client_id: string`

        - `kid_hash: string`

        - `ip_address: optional string or null`

        - `user_agent: optional string or null`

    - `id: optional string`

      Unique identifier for the activity e.g. 'activity_abcd1234'

    - `created_at: optional string`

      When this activity occurred.

      format: date-time

    - `organization_id: optional string or null`

      Organization ID this activity is associated with

    - `organization_uuid: optional string or null`

      Organization UUID where the activity occurred. Null when the activity is not tied to an organization (for example, login and logout events or calls to the Compliance API).

  - `OrgMemberInvitesEnabled object`

    Admin enabled member invites for the organization.

    - `type: optional "org_member_invites_enabled"`

      default: org_member_invites_enabled

    - `actor: APIActor or UserActor or UnauthenticatedUserActor or 9 more`

      - `APIActor object`

        - `type: optional "api_actor"`

          default: api_actor

        - `api_key_id: string`

        - `ip_address: string`

        - `user_agent: string`

      - `UserActor object`

        - `type: optional "user_actor"`

          default: user_actor

        - `email_address: string`

          format: email

        - `ip_address: string`

        - `user_agent: string`

        - `user_id: string`

      - `UnauthenticatedUserActor object`

        - `type: optional "unauthenticated_user_actor"`

          default: unauthenticated_user_actor

        - `ip_address: string`

        - `user_agent: string`

        - `unauthenticated_email_address: optional string or null`

          format: email

      - `AnthropicActor object`

        - `type: optional "anthropic_actor"`

          default: anthropic_actor

        - `email_address: optional string or null`

          format: email

      - `SystemActor object`

        Automated background processing performed by Anthropic systems, acting
        without a user or customer credential.

        - `type: optional "system_actor"`

          default: system_actor

        - `service: optional string or null`

          Name of the automated process that performed the action, when known.

      - `AgentActor object`

        An agent acting under its own identity rather than a user's.

        - `type: optional "agent_actor"`

          default: agent_actor

        - `agent_id: string`

          The agent's ID, such as "cagt_01HX...".

      - `AdminAPIKeyActor object`

        - `type: optional "admin_api_key_actor"`

          default: admin_api_key_actor

        - `admin_api_key_id: string`

        - `ip_address: string`

        - `user_agent: string`

      - `ServiceAccountActor object`

        - `type: optional "service_account_actor"`

          default: service_account_actor

        - `ip_address: string`

        - `service_account_id: string`

        - `user_agent: string`

      - `ScimDirectorySyncActor object`

        - `type: optional "scim_directory_sync_actor"`

          default: scim_directory_sync_actor

        - `directory_id: string`

        - `workos_event_id: string`

        - `idp_connection_type: optional string or null`

      - `FederatedIdentityActor object`

        A federated external workload authenticated via a verified OIDC token.

        Carries the verified issuer, subject, and audience claims from the
        presented JWT.

        - `type: optional "federated_identity_actor"`

          default: federated_identity_actor

        - `issuer: string`

        - `subject: string`

        - `audience: optional array of string`

        - `ip_address: optional string or null`

        - `user_agent: optional string or null`

      - `FederatedActor object`

        An external identity asserted by a trusted provider — a cloud-provider
        gateway or a customer-registered federation issuer — acting without an
        Anthropic-provisioned account or service account.

        - `type: optional "federated_actor"`

          default: federated_actor

        - `provider: Aws or Azure or Gcp or Oidc`

          - `Aws object`

            Asserting party: the AWS account the organization is bound to.

            - `type: optional "aws"`

              default: aws

            - `account_id: string`

            - `signed_principal: string`

              The AWS-signed ARN of the IAM principal that requested the token.

          - `Azure object`

            Asserting party: the Azure subscription the organization is bound to.

            - `type: optional "azure"`

              default: azure

            - `subscription_id: string`

          - `Gcp object`

            Asserting party: the GCP project the organization is bound to.

            - `type: optional "gcp"`

              default: gcp

            - `project_number: string`

          - `Oidc object`

            Asserting party: a customer-registered OIDC federation issuer.

            - `type: optional "oidc"`

              default: oidc

            - `issuer: optional string or null`

              The federation issuer's URL. Null when the presented credential failed verification.

        - `ip_address: optional string or null`

        - `subject: optional string or null`

          The provider's verified identifier for the caller; its form depends on the provider.

        - `user_agent: optional string or null`

      - `AttestedDeviceActor object`

        An attested mobile device authenticated via Apple App Attest.

        - `type: optional "attested_device_actor"`

          default: attested_device_actor

        - `external_client_id: string`

        - `kid_hash: string`

        - `ip_address: optional string or null`

        - `user_agent: optional string or null`

    - `id: optional string`

      Unique identifier for the activity e.g. 'activity_abcd1234'

    - `created_at: optional string`

      When this activity occurred.

      format: date-time

    - `organization_id: optional string or null`

      Organization ID this activity is associated with

    - `organization_uuid: optional string or null`

      Organization UUID where the activity occurred. Null when the activity is not tied to an organization (for example, login and logout events or calls to the Compliance API).

  - `OrgMembersExported object`

    Organization members list was exported as CSV.

    - `type: optional "org_members_exported"`

      default: org_members_exported

    - `actor: APIActor or UserActor or UnauthenticatedUserActor or 9 more`

      - `APIActor object`

        - `type: optional "api_actor"`

          default: api_actor

        - `api_key_id: string`

        - `ip_address: string`

        - `user_agent: string`

      - `UserActor object`

        - `type: optional "user_actor"`

          default: user_actor

        - `email_address: string`

          format: email

        - `ip_address: string`

        - `user_agent: string`

        - `user_id: string`

      - `UnauthenticatedUserActor object`

        - `type: optional "unauthenticated_user_actor"`

          default: unauthenticated_user_actor

        - `ip_address: string`

        - `user_agent: string`

        - `unauthenticated_email_address: optional string or null`

          format: email

      - `AnthropicActor object`

        - `type: optional "anthropic_actor"`

          default: anthropic_actor

        - `email_address: optional string or null`

          format: email

      - `SystemActor object`

        Automated background processing performed by Anthropic systems, acting
        without a user or customer credential.

        - `type: optional "system_actor"`

          default: system_actor

        - `service: optional string or null`

          Name of the automated process that performed the action, when known.

      - `AgentActor object`

        An agent acting under its own identity rather than a user's.

        - `type: optional "agent_actor"`

          default: agent_actor

        - `agent_id: string`

          The agent's ID, such as "cagt_01HX...".

      - `AdminAPIKeyActor object`

        - `type: optional "admin_api_key_actor"`

          default: admin_api_key_actor

        - `admin_api_key_id: string`

        - `ip_address: string`

        - `user_agent: string`

      - `ServiceAccountActor object`

        - `type: optional "service_account_actor"`

          default: service_account_actor

        - `ip_address: string`

        - `service_account_id: string`

        - `user_agent: string`

      - `ScimDirectorySyncActor object`

        - `type: optional "scim_directory_sync_actor"`

          default: scim_directory_sync_actor

        - `directory_id: string`

        - `workos_event_id: string`

        - `idp_connection_type: optional string or null`

      - `FederatedIdentityActor object`

        A federated external workload authenticated via a verified OIDC token.

        Carries the verified issuer, subject, and audience claims from the
        presented JWT.

        - `type: optional "federated_identity_actor"`

          default: federated_identity_actor

        - `issuer: string`

        - `subject: string`

        - `audience: optional array of string`

        - `ip_address: optional string or null`

        - `user_agent: optional string or null`

      - `FederatedActor object`

        An external identity asserted by a trusted provider — a cloud-provider
        gateway or a customer-registered federation issuer — acting without an
        Anthropic-provisioned account or service account.

        - `type: optional "federated_actor"`

          default: federated_actor

        - `provider: Aws or Azure or Gcp or Oidc`

          - `Aws object`

            Asserting party: the AWS account the organization is bound to.

            - `type: optional "aws"`

              default: aws

            - `account_id: string`

            - `signed_principal: string`

              The AWS-signed ARN of the IAM principal that requested the token.

          - `Azure object`

            Asserting party: the Azure subscription the organization is bound to.

            - `type: optional "azure"`

              default: azure

            - `subscription_id: string`

          - `Gcp object`

            Asserting party: the GCP project the organization is bound to.

            - `type: optional "gcp"`

              default: gcp

            - `project_number: string`

          - `Oidc object`

            Asserting party: a customer-registered OIDC federation issuer.

            - `type: optional "oidc"`

              default: oidc

            - `issuer: optional string or null`

              The federation issuer's URL. Null when the presented credential failed verification.

        - `ip_address: optional string or null`

        - `subject: optional string or null`

          The provider's verified identifier for the caller; its form depends on the provider.

        - `user_agent: optional string or null`

      - `AttestedDeviceActor object`

        An attested mobile device authenticated via Apple App Attest.

        - `type: optional "attested_device_actor"`

          default: attested_device_actor

        - `external_client_id: string`

        - `kid_hash: string`

        - `ip_address: optional string or null`

        - `user_agent: optional string or null`

    - `id: optional string`

      Unique identifier for the activity e.g. 'activity_abcd1234'

    - `created_at: optional string`

      When this activity occurred.

      format: date-time

    - `organization_id: optional string or null`

      Organization ID this activity is associated with

    - `organization_uuid: optional string or null`

      Organization UUID where the activity occurred. Null when the activity is not tied to an organization (for example, login and logout events or calls to the Compliance API).

  - `OrgModelDefaultUpdated object`

    An organization or role default model setting was changed by an administrator.

    - `type: optional "org_model_default_updated"`

      default: org_model_default_updated

    - `action: "cleared" or "set" or "unspecified"`

      Whether the default model was set or cleared

      - `"cleared"`

      - `"set"`

      - `"unspecified"`

    - `actor: APIActor or UserActor or UnauthenticatedUserActor or 9 more`

      - `APIActor object`

        - `type: optional "api_actor"`

          default: api_actor

        - `api_key_id: string`

        - `ip_address: string`

        - `user_agent: string`

      - `UserActor object`

        - `type: optional "user_actor"`

          default: user_actor

        - `email_address: string`

          format: email

        - `ip_address: string`

        - `user_agent: string`

        - `user_id: string`

      - `UnauthenticatedUserActor object`

        - `type: optional "unauthenticated_user_actor"`

          default: unauthenticated_user_actor

        - `ip_address: string`

        - `user_agent: string`

        - `unauthenticated_email_address: optional string or null`

          format: email

      - `AnthropicActor object`

        - `type: optional "anthropic_actor"`

          default: anthropic_actor

        - `email_address: optional string or null`

          format: email

      - `SystemActor object`

        Automated background processing performed by Anthropic systems, acting
        without a user or customer credential.

        - `type: optional "system_actor"`

          default: system_actor

        - `service: optional string or null`

          Name of the automated process that performed the action, when known.

      - `AgentActor object`

        An agent acting under its own identity rather than a user's.

        - `type: optional "agent_actor"`

          default: agent_actor

        - `agent_id: string`

          The agent's ID, such as "cagt_01HX...".

      - `AdminAPIKeyActor object`

        - `type: optional "admin_api_key_actor"`

          default: admin_api_key_actor

        - `admin_api_key_id: string`

        - `ip_address: string`

        - `user_agent: string`

      - `ServiceAccountActor object`

        - `type: optional "service_account_actor"`

          default: service_account_actor

        - `ip_address: string`

        - `service_account_id: string`

        - `user_agent: string`

      - `ScimDirectorySyncActor object`

        - `type: optional "scim_directory_sync_actor"`

          default: scim_directory_sync_actor

        - `directory_id: string`

        - `workos_event_id: string`

        - `idp_connection_type: optional string or null`

      - `FederatedIdentityActor object`

        A federated external workload authenticated via a verified OIDC token.

        Carries the verified issuer, subject, and audience claims from the
        presented JWT.

        - `type: optional "federated_identity_actor"`

          default: federated_identity_actor

        - `issuer: string`

        - `subject: string`

        - `audience: optional array of string`

        - `ip_address: optional string or null`

        - `user_agent: optional string or null`

      - `FederatedActor object`

        An external identity asserted by a trusted provider — a cloud-provider
        gateway or a customer-registered federation issuer — acting without an
        Anthropic-provisioned account or service account.

        - `type: optional "federated_actor"`

          default: federated_actor

        - `provider: Aws or Azure or Gcp or Oidc`

          - `Aws object`

            Asserting party: the AWS account the organization is bound to.

            - `type: optional "aws"`

              default: aws

            - `account_id: string`

            - `signed_principal: string`

              The AWS-signed ARN of the IAM principal that requested the token.

          - `Azure object`

            Asserting party: the Azure subscription the organization is bound to.

            - `type: optional "azure"`

              default: azure

            - `subscription_id: string`

          - `Gcp object`

            Asserting party: the GCP project the organization is bound to.

            - `type: optional "gcp"`

              default: gcp

            - `project_number: string`

          - `Oidc object`

            Asserting party: a customer-registered OIDC federation issuer.

            - `type: optional "oidc"`

              default: oidc

            - `issuer: optional string or null`

              The federation issuer's URL. Null when the presented credential failed verification.

        - `ip_address: optional string or null`

        - `subject: optional string or null`

          The provider's verified identifier for the caller; its form depends on the provider.

        - `user_agent: optional string or null`

      - `AttestedDeviceActor object`

        An attested mobile device authenticated via Apple App Attest.

        - `type: optional "attested_device_actor"`

          default: attested_device_actor

        - `external_client_id: string`

        - `kid_hash: string`

        - `ip_address: optional string or null`

        - `user_agent: optional string or null`

    - `override_user_selection: boolean`

      Whether the default is enforced as a fixed default, resetting members' own model selections at the start of each new conversation

    - `principal_id: string`

      Tagged ID of the organization or role the default applies to

    - `principal_type: "org" or "rbac_role" or "unspecified"`

      Whether the default applies to the whole organization or to a single role

      - `"org"`

      - `"rbac_role"`

      - `"unspecified"`

    - `id: optional string`

      Unique identifier for the activity e.g. 'activity_abcd1234'

    - `created_at: optional string`

      When this activity occurred.

      format: date-time

    - `default_model: optional string or null`

      The model set as the default, when the action is set

    - `model_access: optional array of object`

      The per-model access overrides set for this principal; absent when no overrides are configured

      - `api_name: string`

        The model the decision applies to

      - `enabled: boolean`

        Whether members with this principal may select the model

      - `max_effort_level: optional string or null`

        The highest effort level members may select for this model, when capped

    - `organization_id: optional string or null`

      Organization ID this activity is associated with

    - `organization_uuid: optional string or null`

      Organization UUID where the activity occurred. Null when the activity is not tied to an organization (for example, login and logout events or calls to the Compliance API).

  - `OrgModelLowAgenticModeUpdated object`

    An administrator turned efficient mode for unified Chat and Cowork on or off for an organization or a role.

    - `type: optional "org_model_low_agentic_mode_updated"`

      default: org_model_low_agentic_mode_updated

    - `actor: APIActor or UserActor or UnauthenticatedUserActor or 9 more`

      - `APIActor object`

        - `type: optional "api_actor"`

          default: api_actor

        - `api_key_id: string`

        - `ip_address: string`

        - `user_agent: string`

      - `UserActor object`

        - `type: optional "user_actor"`

          default: user_actor

        - `email_address: string`

          format: email

        - `ip_address: string`

        - `user_agent: string`

        - `user_id: string`

      - `UnauthenticatedUserActor object`

        - `type: optional "unauthenticated_user_actor"`

          default: unauthenticated_user_actor

        - `ip_address: string`

        - `user_agent: string`

        - `unauthenticated_email_address: optional string or null`

          format: email

      - `AnthropicActor object`

        - `type: optional "anthropic_actor"`

          default: anthropic_actor

        - `email_address: optional string or null`

          format: email

      - `SystemActor object`

        Automated background processing performed by Anthropic systems, acting
        without a user or customer credential.

        - `type: optional "system_actor"`

          default: system_actor

        - `service: optional string or null`

          Name of the automated process that performed the action, when known.

      - `AgentActor object`

        An agent acting under its own identity rather than a user's.

        - `type: optional "agent_actor"`

          default: agent_actor

        - `agent_id: string`

          The agent's ID, such as "cagt_01HX...".

      - `AdminAPIKeyActor object`

        - `type: optional "admin_api_key_actor"`

          default: admin_api_key_actor

        - `admin_api_key_id: string`

        - `ip_address: string`

        - `user_agent: string`

      - `ServiceAccountActor object`

        - `type: optional "service_account_actor"`

          default: service_account_actor

        - `ip_address: string`

        - `service_account_id: string`

        - `user_agent: string`

      - `ScimDirectorySyncActor object`

        - `type: optional "scim_directory_sync_actor"`

          default: scim_directory_sync_actor

        - `directory_id: string`

        - `workos_event_id: string`

        - `idp_connection_type: optional string or null`

      - `FederatedIdentityActor object`

        A federated external workload authenticated via a verified OIDC token.

        Carries the verified issuer, subject, and audience claims from the
        presented JWT.

        - `type: optional "federated_identity_actor"`

          default: federated_identity_actor

        - `issuer: string`

        - `subject: string`

        - `audience: optional array of string`

        - `ip_address: optional string or null`

        - `user_agent: optional string or null`

      - `FederatedActor object`

        An external identity asserted by a trusted provider — a cloud-provider
        gateway or a customer-registered federation issuer — acting without an
        Anthropic-provisioned account or service account.

        - `type: optional "federated_actor"`

          default: federated_actor

        - `provider: Aws or Azure or Gcp or Oidc`

          - `Aws object`

            Asserting party: the AWS account the organization is bound to.

            - `type: optional "aws"`

              default: aws

            - `account_id: string`

            - `signed_principal: string`

              The AWS-signed ARN of the IAM principal that requested the token.

          - `Azure object`

            Asserting party: the Azure subscription the organization is bound to.

            - `type: optional "azure"`

              default: azure

            - `subscription_id: string`

          - `Gcp object`

            Asserting party: the GCP project the organization is bound to.

            - `type: optional "gcp"`

              default: gcp

            - `project_number: string`

          - `Oidc object`

            Asserting party: a customer-registered OIDC federation issuer.

            - `type: optional "oidc"`

              default: oidc

            - `issuer: optional string or null`

              The federation issuer's URL. Null when the presented credential failed verification.

        - `ip_address: optional string or null`

        - `subject: optional string or null`

          The provider's verified identifier for the caller; its form depends on the provider.

        - `user_agent: optional string or null`

      - `AttestedDeviceActor object`

        An attested mobile device authenticated via Apple App Attest.

        - `type: optional "attested_device_actor"`

          default: attested_device_actor

        - `external_client_id: string`

        - `kid_hash: string`

        - `ip_address: optional string or null`

        - `user_agent: optional string or null`

    - `enabled: boolean`

      Whether efficient mode for unified Chat and Cowork is now turned on for the organization or role

    - `principal_id: string`

      Tagged ID of the organization or role the change applies to

    - `principal_type: "org" or "rbac_role" or "unspecified"`

      Whether the change applies to the whole organization or to a single role

      - `"org"`

      - `"rbac_role"`

      - `"unspecified"`

    - `id: optional string`

      Unique identifier for the activity e.g. 'activity_abcd1234'

    - `created_at: optional string`

      When this activity occurred.

      format: date-time

    - `organization_id: optional string or null`

      Organization ID this activity is associated with

    - `organization_uuid: optional string or null`

      Organization UUID where the activity occurred. Null when the activity is not tied to an organization (for example, login and logout events or calls to the Compliance API).

  - `OrgModelRouterUpdated object`

    An administrator turned the model router for unified Chat and Cowork on or off for an organization or a role.

    - `type: optional "org_model_router_updated"`

      default: org_model_router_updated

    - `actor: APIActor or UserActor or UnauthenticatedUserActor or 9 more`

      - `APIActor object`

        - `type: optional "api_actor"`

          default: api_actor

        - `api_key_id: string`

        - `ip_address: string`

        - `user_agent: string`

      - `UserActor object`

        - `type: optional "user_actor"`

          default: user_actor

        - `email_address: string`

          format: email

        - `ip_address: string`

        - `user_agent: string`

        - `user_id: string`

      - `UnauthenticatedUserActor object`

        - `type: optional "unauthenticated_user_actor"`

          default: unauthenticated_user_actor

        - `ip_address: string`

        - `user_agent: string`

        - `unauthenticated_email_address: optional string or null`

          format: email

      - `AnthropicActor object`

        - `type: optional "anthropic_actor"`

          default: anthropic_actor

        - `email_address: optional string or null`

          format: email

      - `SystemActor object`

        Automated background processing performed by Anthropic systems, acting
        without a user or customer credential.

        - `type: optional "system_actor"`

          default: system_actor

        - `service: optional string or null`

          Name of the automated process that performed the action, when known.

      - `AgentActor object`

        An agent acting under its own identity rather than a user's.

        - `type: optional "agent_actor"`

          default: agent_actor

        - `agent_id: string`

          The agent's ID, such as "cagt_01HX...".

      - `AdminAPIKeyActor object`

        - `type: optional "admin_api_key_actor"`

          default: admin_api_key_actor

        - `admin_api_key_id: string`

        - `ip_address: string`

        - `user_agent: string`

      - `ServiceAccountActor object`

        - `type: optional "service_account_actor"`

          default: service_account_actor

        - `ip_address: string`

        - `service_account_id: string`

        - `user_agent: string`

      - `ScimDirectorySyncActor object`

        - `type: optional "scim_directory_sync_actor"`

          default: scim_directory_sync_actor

        - `directory_id: string`

        - `workos_event_id: string`

        - `idp_connection_type: optional string or null`

      - `FederatedIdentityActor object`

        A federated external workload authenticated via a verified OIDC token.

        Carries the verified issuer, subject, and audience claims from the
        presented JWT.

        - `type: optional "federated_identity_actor"`

          default: federated_identity_actor

        - `issuer: string`

        - `subject: string`

        - `audience: optional array of string`

        - `ip_address: optional string or null`

        - `user_agent: optional string or null`

      - `FederatedActor object`

        An external identity asserted by a trusted provider — a cloud-provider
        gateway or a customer-registered federation issuer — acting without an
        Anthropic-provisioned account or service account.

        - `type: optional "federated_actor"`

          default: federated_actor

        - `provider: Aws or Azure or Gcp or Oidc`

          - `Aws object`

            Asserting party: the AWS account the organization is bound to.

            - `type: optional "aws"`

              default: aws

            - `account_id: string`

            - `signed_principal: string`

              The AWS-signed ARN of the IAM principal that requested the token.

          - `Azure object`

            Asserting party: the Azure subscription the organization is bound to.

            - `type: optional "azure"`

              default: azure

            - `subscription_id: string`

          - `Gcp object`

            Asserting party: the GCP project the organization is bound to.

            - `type: optional "gcp"`

              default: gcp

            - `project_number: string`

          - `Oidc object`

            Asserting party: a customer-registered OIDC federation issuer.

            - `type: optional "oidc"`

              default: oidc

            - `issuer: optional string or null`

              The federation issuer's URL. Null when the presented credential failed verification.

        - `ip_address: optional string or null`

        - `subject: optional string or null`

          The provider's verified identifier for the caller; its form depends on the provider.

        - `user_agent: optional string or null`

      - `AttestedDeviceActor object`

        An attested mobile device authenticated via Apple App Attest.

        - `type: optional "attested_device_actor"`

          default: attested_device_actor

        - `external_client_id: string`

        - `kid_hash: string`

        - `ip_address: optional string or null`

        - `user_agent: optional string or null`

    - `enabled: boolean`

      Whether the model router for unified Chat and Cowork is now turned on for the organization or role

    - `principal_id: string`

      Tagged ID of the organization or role the change applies to

    - `principal_type: "org" or "rbac_role" or "unspecified"`

      Whether the change applies to the whole organization or to a single role

      - `"org"`

      - `"rbac_role"`

      - `"unspecified"`

    - `id: optional string`

      Unique identifier for the activity e.g. 'activity_abcd1234'

    - `created_at: optional string`

      When this activity occurred.

      format: date-time

    - `enabled_for_admins: optional boolean or null`

      Whether the model router is now selected for the built-in Admin role. When it is selected, `enabled` is false. Null if this update did not change that selection.

    - `enabled_for_owners: optional boolean or null`

      Whether the model router is now selected for the built-in Owner and Primary Owner roles. When it is selected, `enabled` is false. Null if this update did not change that selection.

    - `organization_id: optional string or null`

      Organization ID this activity is associated with

    - `organization_uuid: optional string or null`

      Organization UUID where the activity occurred. Null when the activity is not tied to an organization (for example, login and logout events or calls to the Compliance API).

  - `OrgOfficeAgentsOtlpSettingsUpdated object`

    The organization's Office agents OpenTelemetry monitoring export settings were updated.

    - `type: optional "org_office_agents_otlp_settings_updated"`

      default: org_office_agents_otlp_settings_updated

    - `actor: APIActor or UserActor or UnauthenticatedUserActor or 9 more`

      - `APIActor object`

        - `type: optional "api_actor"`

          default: api_actor

        - `api_key_id: string`

        - `ip_address: string`

        - `user_agent: string`

      - `UserActor object`

        - `type: optional "user_actor"`

          default: user_actor

        - `email_address: string`

          format: email

        - `ip_address: string`

        - `user_agent: string`

        - `user_id: string`

      - `UnauthenticatedUserActor object`

        - `type: optional "unauthenticated_user_actor"`

          default: unauthenticated_user_actor

        - `ip_address: string`

        - `user_agent: string`

        - `unauthenticated_email_address: optional string or null`

          format: email

      - `AnthropicActor object`

        - `type: optional "anthropic_actor"`

          default: anthropic_actor

        - `email_address: optional string or null`

          format: email

      - `SystemActor object`

        Automated background processing performed by Anthropic systems, acting
        without a user or customer credential.

        - `type: optional "system_actor"`

          default: system_actor

        - `service: optional string or null`

          Name of the automated process that performed the action, when known.

      - `AgentActor object`

        An agent acting under its own identity rather than a user's.

        - `type: optional "agent_actor"`

          default: agent_actor

        - `agent_id: string`

          The agent's ID, such as "cagt_01HX...".

      - `AdminAPIKeyActor object`

        - `type: optional "admin_api_key_actor"`

          default: admin_api_key_actor

        - `admin_api_key_id: string`

        - `ip_address: string`

        - `user_agent: string`

      - `ServiceAccountActor object`

        - `type: optional "service_account_actor"`

          default: service_account_actor

        - `ip_address: string`

        - `service_account_id: string`

        - `user_agent: string`

      - `ScimDirectorySyncActor object`

        - `type: optional "scim_directory_sync_actor"`

          default: scim_directory_sync_actor

        - `directory_id: string`

        - `workos_event_id: string`

        - `idp_connection_type: optional string or null`

      - `FederatedIdentityActor object`

        A federated external workload authenticated via a verified OIDC token.

        Carries the verified issuer, subject, and audience claims from the
        presented JWT.

        - `type: optional "federated_identity_actor"`

          default: federated_identity_actor

        - `issuer: string`

        - `subject: string`

        - `audience: optional array of string`

        - `ip_address: optional string or null`

        - `user_agent: optional string or null`

      - `FederatedActor object`

        An external identity asserted by a trusted provider — a cloud-provider
        gateway or a customer-registered federation issuer — acting without an
        Anthropic-provisioned account or service account.

        - `type: optional "federated_actor"`

          default: federated_actor

        - `provider: Aws or Azure or Gcp or Oidc`

          - `Aws object`

            Asserting party: the AWS account the organization is bound to.

            - `type: optional "aws"`

              default: aws

            - `account_id: string`

            - `signed_principal: string`

              The AWS-signed ARN of the IAM principal that requested the token.

          - `Azure object`

            Asserting party: the Azure subscription the organization is bound to.

            - `type: optional "azure"`

              default: azure

            - `subscription_id: string`

          - `Gcp object`

            Asserting party: the GCP project the organization is bound to.

            - `type: optional "gcp"`

              default: gcp

            - `project_number: string`

          - `Oidc object`

            Asserting party: a customer-registered OIDC federation issuer.

            - `type: optional "oidc"`

              default: oidc

            - `issuer: optional string or null`

              The federation issuer's URL. Null when the presented credential failed verification.

        - `ip_address: optional string or null`

        - `subject: optional string or null`

          The provider's verified identifier for the caller; its form depends on the provider.

        - `user_agent: optional string or null`

      - `AttestedDeviceActor object`

        An attested mobile device authenticated via Apple App Attest.

        - `type: optional "attested_device_actor"`

          default: attested_device_actor

        - `external_client_id: string`

        - `kid_hash: string`

        - `ip_address: optional string or null`

        - `user_agent: optional string or null`

    - `id: optional string`

      Unique identifier for the activity e.g. 'activity_abcd1234'

    - `created_at: optional string`

      When this activity occurred.

      format: date-time

    - `new_otlp_protocol: optional string or null`

      The OpenTelemetry export protocol after the change. Null if the protocol is unset or was not itself modified by this update.

    - `organization_id: optional string or null`

      Organization ID this activity is associated with

    - `organization_uuid: optional string or null`

      Organization UUID where the activity occurred. Null when the activity is not tied to an organization (for example, login and logout events or calls to the Compliance API).

    - `otlp_endpoint_change: optional "changed" or "cleared" or "set" or "unspecified" or null`

      Whether the OpenTelemetry export endpoint was set, changed, or cleared. 'set' is recorded when an endpoint is saved where there was none, 'changed' when a saved endpoint is replaced by a different value, and 'cleared' when a saved endpoint is removed. Null if this update did not modify the endpoint. The endpoint itself is never included.

      - `"changed"`

      - `"cleared"`

      - `"set"`

      - `"unspecified"`

    - `otlp_headers_change: optional "cleared" or "set" or "unspecified" or null`

      Whether the OpenTelemetry export headers were set or cleared. 'set' is recorded for any non-empty submission, including resubmission of an unchanged value. Header values are never included. Null if this update did not set or clear the headers.

      - `"cleared"`

      - `"set"`

      - `"unspecified"`

    - `previous_otlp_protocol: optional string or null`

      The OpenTelemetry export protocol before the change. Null if the protocol was previously unset or was not itself modified by this update.

  - `OrgParentJoinProposalCreated object`

    Organization parent join proposal was created.

    - `type: optional "org_parent_join_proposal_created"`

      default: org_parent_join_proposal_created

    - `actor: APIActor or UserActor or UnauthenticatedUserActor or 9 more`

      - `APIActor object`

        - `type: optional "api_actor"`

          default: api_actor

        - `api_key_id: string`

        - `ip_address: string`

        - `user_agent: string`

      - `UserActor object`

        - `type: optional "user_actor"`

          default: user_actor

        - `email_address: string`

          format: email

        - `ip_address: string`

        - `user_agent: string`

        - `user_id: string`

      - `UnauthenticatedUserActor object`

        - `type: optional "unauthenticated_user_actor"`

          default: unauthenticated_user_actor

        - `ip_address: string`

        - `user_agent: string`

        - `unauthenticated_email_address: optional string or null`

          format: email

      - `AnthropicActor object`

        - `type: optional "anthropic_actor"`

          default: anthropic_actor

        - `email_address: optional string or null`

          format: email

      - `SystemActor object`

        Automated background processing performed by Anthropic systems, acting
        without a user or customer credential.

        - `type: optional "system_actor"`

          default: system_actor

        - `service: optional string or null`

          Name of the automated process that performed the action, when known.

      - `AgentActor object`

        An agent acting under its own identity rather than a user's.

        - `type: optional "agent_actor"`

          default: agent_actor

        - `agent_id: string`

          The agent's ID, such as "cagt_01HX...".

      - `AdminAPIKeyActor object`

        - `type: optional "admin_api_key_actor"`

          default: admin_api_key_actor

        - `admin_api_key_id: string`

        - `ip_address: string`

        - `user_agent: string`

      - `ServiceAccountActor object`

        - `type: optional "service_account_actor"`

          default: service_account_actor

        - `ip_address: string`

        - `service_account_id: string`

        - `user_agent: string`

      - `ScimDirectorySyncActor object`

        - `type: optional "scim_directory_sync_actor"`

          default: scim_directory_sync_actor

        - `directory_id: string`

        - `workos_event_id: string`

        - `idp_connection_type: optional string or null`

      - `FederatedIdentityActor object`

        A federated external workload authenticated via a verified OIDC token.

        Carries the verified issuer, subject, and audience claims from the
        presented JWT.

        - `type: optional "federated_identity_actor"`

          default: federated_identity_actor

        - `issuer: string`

        - `subject: string`

        - `audience: optional array of string`

        - `ip_address: optional string or null`

        - `user_agent: optional string or null`

      - `FederatedActor object`

        An external identity asserted by a trusted provider — a cloud-provider
        gateway or a customer-registered federation issuer — acting without an
        Anthropic-provisioned account or service account.

        - `type: optional "federated_actor"`

          default: federated_actor

        - `provider: Aws or Azure or Gcp or Oidc`

          - `Aws object`

            Asserting party: the AWS account the organization is bound to.

            - `type: optional "aws"`

              default: aws

            - `account_id: string`

            - `signed_principal: string`

              The AWS-signed ARN of the IAM principal that requested the token.

          - `Azure object`

            Asserting party: the Azure subscription the organization is bound to.

            - `type: optional "azure"`

              default: azure

            - `subscription_id: string`

          - `Gcp object`

            Asserting party: the GCP project the organization is bound to.

            - `type: optional "gcp"`

              default: gcp

            - `project_number: string`

          - `Oidc object`

            Asserting party: a customer-registered OIDC federation issuer.

            - `type: optional "oidc"`

              default: oidc

            - `issuer: optional string or null`

              The federation issuer's URL. Null when the presented credential failed verification.

        - `ip_address: optional string or null`

        - `subject: optional string or null`

          The provider's verified identifier for the caller; its form depends on the provider.

        - `user_agent: optional string or null`

      - `AttestedDeviceActor object`

        An attested mobile device authenticated via Apple App Attest.

        - `type: optional "attested_device_actor"`

          default: attested_device_actor

        - `external_client_id: string`

        - `kid_hash: string`

        - `ip_address: optional string or null`

        - `user_agent: optional string or null`

    - `id: optional string`

      Unique identifier for the activity e.g. 'activity_abcd1234'

    - `created_at: optional string`

      When this activity occurred.

      format: date-time

    - `incoming_organization_uuid: optional string or null`

      The UUID of the organization proposed to join the parent organization. Not set on events recorded before this field existed.

    - `organization_id: optional string or null`

      Organization ID this activity is associated with

    - `organization_uuid: optional string or null`

      Organization UUID where the activity occurred. Null when the activity is not tied to an organization (for example, login and logout events or calls to the Compliance API).

    - `incoming_organization_id: optional string or null`

      **Deprecated**

      The organization proposed to join the parent organization, e.g. "org_01HX...". Not set on events recorded before this field existed. Deprecated: use incoming_organization_uuid instead.

  - `OrgParentSearchPerformed object`

    Organization parent search was performed.

    - `type: optional "org_parent_search_performed"`

      default: org_parent_search_performed

    - `actor: APIActor or UserActor or UnauthenticatedUserActor or 9 more`

      - `APIActor object`

        - `type: optional "api_actor"`

          default: api_actor

        - `api_key_id: string`

        - `ip_address: string`

        - `user_agent: string`

      - `UserActor object`

        - `type: optional "user_actor"`

          default: user_actor

        - `email_address: string`

          format: email

        - `ip_address: string`

        - `user_agent: string`

        - `user_id: string`

      - `UnauthenticatedUserActor object`

        - `type: optional "unauthenticated_user_actor"`

          default: unauthenticated_user_actor

        - `ip_address: string`

        - `user_agent: string`

        - `unauthenticated_email_address: optional string or null`

          format: email

      - `AnthropicActor object`

        - `type: optional "anthropic_actor"`

          default: anthropic_actor

        - `email_address: optional string or null`

          format: email

      - `SystemActor object`

        Automated background processing performed by Anthropic systems, acting
        without a user or customer credential.

        - `type: optional "system_actor"`

          default: system_actor

        - `service: optional string or null`

          Name of the automated process that performed the action, when known.

      - `AgentActor object`

        An agent acting under its own identity rather than a user's.

        - `type: optional "agent_actor"`

          default: agent_actor

        - `agent_id: string`

          The agent's ID, such as "cagt_01HX...".

      - `AdminAPIKeyActor object`

        - `type: optional "admin_api_key_actor"`

          default: admin_api_key_actor

        - `admin_api_key_id: string`

        - `ip_address: string`

        - `user_agent: string`

      - `ServiceAccountActor object`

        - `type: optional "service_account_actor"`

          default: service_account_actor

        - `ip_address: string`

        - `service_account_id: string`

        - `user_agent: string`

      - `ScimDirectorySyncActor object`

        - `type: optional "scim_directory_sync_actor"`

          default: scim_directory_sync_actor

        - `directory_id: string`

        - `workos_event_id: string`

        - `idp_connection_type: optional string or null`

      - `FederatedIdentityActor object`

        A federated external workload authenticated via a verified OIDC token.

        Carries the verified issuer, subject, and audience claims from the
        presented JWT.

        - `type: optional "federated_identity_actor"`

          default: federated_identity_actor

        - `issuer: string`

        - `subject: string`

        - `audience: optional array of string`

        - `ip_address: optional string or null`

        - `user_agent: optional string or null`

      - `FederatedActor object`

        An external identity asserted by a trusted provider — a cloud-provider
        gateway or a customer-registered federation issuer — acting without an
        Anthropic-provisioned account or service account.

        - `type: optional "federated_actor"`

          default: federated_actor

        - `provider: Aws or Azure or Gcp or Oidc`

          - `Aws object`

            Asserting party: the AWS account the organization is bound to.

            - `type: optional "aws"`

              default: aws

            - `account_id: string`

            - `signed_principal: string`

              The AWS-signed ARN of the IAM principal that requested the token.

          - `Azure object`

            Asserting party: the Azure subscription the organization is bound to.

            - `type: optional "azure"`

              default: azure

            - `subscription_id: string`

          - `Gcp object`

            Asserting party: the GCP project the organization is bound to.

            - `type: optional "gcp"`

              default: gcp

            - `project_number: string`

          - `Oidc object`

            Asserting party: a customer-registered OIDC federation issuer.

            - `type: optional "oidc"`

              default: oidc

            - `issuer: optional string or null`

              The federation issuer's URL. Null when the presented credential failed verification.

        - `ip_address: optional string or null`

        - `subject: optional string or null`

          The provider's verified identifier for the caller; its form depends on the provider.

        - `user_agent: optional string or null`

      - `AttestedDeviceActor object`

        An attested mobile device authenticated via Apple App Attest.

        - `type: optional "attested_device_actor"`

          default: attested_device_actor

        - `external_client_id: string`

        - `kid_hash: string`

        - `ip_address: optional string or null`

        - `user_agent: optional string or null`

    - `id: optional string`

      Unique identifier for the activity e.g. 'activity_abcd1234'

    - `created_at: optional string`

      When this activity occurred.

      format: date-time

    - `organization_id: optional string or null`

      Organization ID this activity is associated with

    - `organization_uuid: optional string or null`

      Organization UUID where the activity occurred. Null when the activity is not tied to an organization (for example, login and logout events or calls to the Compliance API).

  - `OrgProductDataDeletionRequested object`

    Deletion of a product's data for all members of the organization was requested.

    - `type: optional "org_product_data_deletion_requested"`

      default: org_product_data_deletion_requested

    - `actor: APIActor or UserActor or UnauthenticatedUserActor or 9 more`

      - `APIActor object`

        - `type: optional "api_actor"`

          default: api_actor

        - `api_key_id: string`

        - `ip_address: string`

        - `user_agent: string`

      - `UserActor object`

        - `type: optional "user_actor"`

          default: user_actor

        - `email_address: string`

          format: email

        - `ip_address: string`

        - `user_agent: string`

        - `user_id: string`

      - `UnauthenticatedUserActor object`

        - `type: optional "unauthenticated_user_actor"`

          default: unauthenticated_user_actor

        - `ip_address: string`

        - `user_agent: string`

        - `unauthenticated_email_address: optional string or null`

          format: email

      - `AnthropicActor object`

        - `type: optional "anthropic_actor"`

          default: anthropic_actor

        - `email_address: optional string or null`

          format: email

      - `SystemActor object`

        Automated background processing performed by Anthropic systems, acting
        without a user or customer credential.

        - `type: optional "system_actor"`

          default: system_actor

        - `service: optional string or null`

          Name of the automated process that performed the action, when known.

      - `AgentActor object`

        An agent acting under its own identity rather than a user's.

        - `type: optional "agent_actor"`

          default: agent_actor

        - `agent_id: string`

          The agent's ID, such as "cagt_01HX...".

      - `AdminAPIKeyActor object`

        - `type: optional "admin_api_key_actor"`

          default: admin_api_key_actor

        - `admin_api_key_id: string`

        - `ip_address: string`

        - `user_agent: string`

      - `ServiceAccountActor object`

        - `type: optional "service_account_actor"`

          default: service_account_actor

        - `ip_address: string`

        - `service_account_id: string`

        - `user_agent: string`

      - `ScimDirectorySyncActor object`

        - `type: optional "scim_directory_sync_actor"`

          default: scim_directory_sync_actor

        - `directory_id: string`

        - `workos_event_id: string`

        - `idp_connection_type: optional string or null`

      - `FederatedIdentityActor object`

        A federated external workload authenticated via a verified OIDC token.

        Carries the verified issuer, subject, and audience claims from the
        presented JWT.

        - `type: optional "federated_identity_actor"`

          default: federated_identity_actor

        - `issuer: string`

        - `subject: string`

        - `audience: optional array of string`

        - `ip_address: optional string or null`

        - `user_agent: optional string or null`

      - `FederatedActor object`

        An external identity asserted by a trusted provider — a cloud-provider
        gateway or a customer-registered federation issuer — acting without an
        Anthropic-provisioned account or service account.

        - `type: optional "federated_actor"`

          default: federated_actor

        - `provider: Aws or Azure or Gcp or Oidc`

          - `Aws object`

            Asserting party: the AWS account the organization is bound to.

            - `type: optional "aws"`

              default: aws

            - `account_id: string`

            - `signed_principal: string`

              The AWS-signed ARN of the IAM principal that requested the token.

          - `Azure object`

            Asserting party: the Azure subscription the organization is bound to.

            - `type: optional "azure"`

              default: azure

            - `subscription_id: string`

          - `Gcp object`

            Asserting party: the GCP project the organization is bound to.

            - `type: optional "gcp"`

              default: gcp

            - `project_number: string`

          - `Oidc object`

            Asserting party: a customer-registered OIDC federation issuer.

            - `type: optional "oidc"`

              default: oidc

            - `issuer: optional string or null`

              The federation issuer's URL. Null when the presented credential failed verification.

        - `ip_address: optional string or null`

        - `subject: optional string or null`

          The provider's verified identifier for the caller; its form depends on the provider.

        - `user_agent: optional string or null`

      - `AttestedDeviceActor object`

        An attested mobile device authenticated via Apple App Attest.

        - `type: optional "attested_device_actor"`

          default: attested_device_actor

        - `external_client_id: string`

        - `kid_hash: string`

        - `ip_address: optional string or null`

        - `user_agent: optional string or null`

    - `product: "claude_duet" or "unspecified"`

      The product whose data is to be deleted.

      - `"claude_duet"`

      - `"unspecified"`

    - `id: optional string`

      Unique identifier for the activity e.g. 'activity_abcd1234'

    - `created_at: optional string`

      When this activity occurred.

      format: date-time

    - `organization_id: optional string or null`

      Organization ID this activity is associated with

    - `organization_uuid: optional string or null`

      Organization UUID where the activity occurred. Null when the activity is not tied to an organization (for example, login and logout events or calls to the Compliance API).

  - `OrgPurviewSensitivityLabelUpdated object`

    A Microsoft Purview sensitivity label was added to or removed from the organization's list of blocked labels.

    - `type: optional "org_purview_sensitivity_label_updated"`

      default: org_purview_sensitivity_label_updated

    - `action: "blocked" or "unblocked" or "unspecified"`

      "blocked" when the label was added to the organization's list of blocked labels, or "unblocked" when it was removed from it, either on its own or as part of unlinking the tenant.

      - `"blocked"`

      - `"unblocked"`

      - `"unspecified"`

    - `actor: APIActor or UserActor or UnauthenticatedUserActor or 9 more`

      - `APIActor object`

        - `type: optional "api_actor"`

          default: api_actor

        - `api_key_id: string`

        - `ip_address: string`

        - `user_agent: string`

      - `UserActor object`

        - `type: optional "user_actor"`

          default: user_actor

        - `email_address: string`

          format: email

        - `ip_address: string`

        - `user_agent: string`

        - `user_id: string`

      - `UnauthenticatedUserActor object`

        - `type: optional "unauthenticated_user_actor"`

          default: unauthenticated_user_actor

        - `ip_address: string`

        - `user_agent: string`

        - `unauthenticated_email_address: optional string or null`

          format: email

      - `AnthropicActor object`

        - `type: optional "anthropic_actor"`

          default: anthropic_actor

        - `email_address: optional string or null`

          format: email

      - `SystemActor object`

        Automated background processing performed by Anthropic systems, acting
        without a user or customer credential.

        - `type: optional "system_actor"`

          default: system_actor

        - `service: optional string or null`

          Name of the automated process that performed the action, when known.

      - `AgentActor object`

        An agent acting under its own identity rather than a user's.

        - `type: optional "agent_actor"`

          default: agent_actor

        - `agent_id: string`

          The agent's ID, such as "cagt_01HX...".

      - `AdminAPIKeyActor object`

        - `type: optional "admin_api_key_actor"`

          default: admin_api_key_actor

        - `admin_api_key_id: string`

        - `ip_address: string`

        - `user_agent: string`

      - `ServiceAccountActor object`

        - `type: optional "service_account_actor"`

          default: service_account_actor

        - `ip_address: string`

        - `service_account_id: string`

        - `user_agent: string`

      - `ScimDirectorySyncActor object`

        - `type: optional "scim_directory_sync_actor"`

          default: scim_directory_sync_actor

        - `directory_id: string`

        - `workos_event_id: string`

        - `idp_connection_type: optional string or null`

      - `FederatedIdentityActor object`

        A federated external workload authenticated via a verified OIDC token.

        Carries the verified issuer, subject, and audience claims from the
        presented JWT.

        - `type: optional "federated_identity_actor"`

          default: federated_identity_actor

        - `issuer: string`

        - `subject: string`

        - `audience: optional array of string`

        - `ip_address: optional string or null`

        - `user_agent: optional string or null`

      - `FederatedActor object`

        An external identity asserted by a trusted provider — a cloud-provider
        gateway or a customer-registered federation issuer — acting without an
        Anthropic-provisioned account or service account.

        - `type: optional "federated_actor"`

          default: federated_actor

        - `provider: Aws or Azure or Gcp or Oidc`

          - `Aws object`

            Asserting party: the AWS account the organization is bound to.

            - `type: optional "aws"`

              default: aws

            - `account_id: string`

            - `signed_principal: string`

              The AWS-signed ARN of the IAM principal that requested the token.

          - `Azure object`

            Asserting party: the Azure subscription the organization is bound to.

            - `type: optional "azure"`

              default: azure

            - `subscription_id: string`

          - `Gcp object`

            Asserting party: the GCP project the organization is bound to.

            - `type: optional "gcp"`

              default: gcp

            - `project_number: string`

          - `Oidc object`

            Asserting party: a customer-registered OIDC federation issuer.

            - `type: optional "oidc"`

              default: oidc

            - `issuer: optional string or null`

              The federation issuer's URL. Null when the presented credential failed verification.

        - `ip_address: optional string or null`

        - `subject: optional string or null`

          The provider's verified identifier for the caller; its form depends on the provider.

        - `user_agent: optional string or null`

      - `AttestedDeviceActor object`

        An attested mobile device authenticated via Apple App Attest.

        - `type: optional "attested_device_actor"`

          default: attested_device_actor

        - `external_client_id: string`

        - `kid_hash: string`

        - `ip_address: optional string or null`

        - `user_agent: optional string or null`

    - `entra_tenant_id: string`

      Directory (tenant) ID of the Microsoft Entra tenant that the label belongs to.

    - `label_id: string`

      ID of the sensitivity label in Microsoft Purview.

    - `id: optional string`

      Unique identifier for the activity e.g. 'activity_abcd1234'

    - `created_at: optional string`

      When this activity occurred.

      format: date-time

    - `organization_id: optional string or null`

      Organization ID this activity is associated with

    - `organization_uuid: optional string or null`

      Organization UUID where the activity occurred. Null when the activity is not tied to an organization (for example, login and logout events or calls to the Compliance API).

  - `OrgSSOAddInitiated object`

    Organization SSO setup was initiated.

    - `type: optional "org_sso_add_initiated"`

      default: org_sso_add_initiated

    - `actor: APIActor or UserActor or UnauthenticatedUserActor or 9 more`

      - `APIActor object`

        - `type: optional "api_actor"`

          default: api_actor

        - `api_key_id: string`

        - `ip_address: string`

        - `user_agent: string`

      - `UserActor object`

        - `type: optional "user_actor"`

          default: user_actor

        - `email_address: string`

          format: email

        - `ip_address: string`

        - `user_agent: string`

        - `user_id: string`

      - `UnauthenticatedUserActor object`

        - `type: optional "unauthenticated_user_actor"`

          default: unauthenticated_user_actor

        - `ip_address: string`

        - `user_agent: string`

        - `unauthenticated_email_address: optional string or null`

          format: email

      - `AnthropicActor object`

        - `type: optional "anthropic_actor"`

          default: anthropic_actor

        - `email_address: optional string or null`

          format: email

      - `SystemActor object`

        Automated background processing performed by Anthropic systems, acting
        without a user or customer credential.

        - `type: optional "system_actor"`

          default: system_actor

        - `service: optional string or null`

          Name of the automated process that performed the action, when known.

      - `AgentActor object`

        An agent acting under its own identity rather than a user's.

        - `type: optional "agent_actor"`

          default: agent_actor

        - `agent_id: string`

          The agent's ID, such as "cagt_01HX...".

      - `AdminAPIKeyActor object`

        - `type: optional "admin_api_key_actor"`

          default: admin_api_key_actor

        - `admin_api_key_id: string`

        - `ip_address: string`

        - `user_agent: string`

      - `ServiceAccountActor object`

        - `type: optional "service_account_actor"`

          default: service_account_actor

        - `ip_address: string`

        - `service_account_id: string`

        - `user_agent: string`

      - `ScimDirectorySyncActor object`

        - `type: optional "scim_directory_sync_actor"`

          default: scim_directory_sync_actor

        - `directory_id: string`

        - `workos_event_id: string`

        - `idp_connection_type: optional string or null`

      - `FederatedIdentityActor object`

        A federated external workload authenticated via a verified OIDC token.

        Carries the verified issuer, subject, and audience claims from the
        presented JWT.

        - `type: optional "federated_identity_actor"`

          default: federated_identity_actor

        - `issuer: string`

        - `subject: string`

        - `audience: optional array of string`

        - `ip_address: optional string or null`

        - `user_agent: optional string or null`

      - `FederatedActor object`

        An external identity asserted by a trusted provider — a cloud-provider
        gateway or a customer-registered federation issuer — acting without an
        Anthropic-provisioned account or service account.

        - `type: optional "federated_actor"`

          default: federated_actor

        - `provider: Aws or Azure or Gcp or Oidc`

          - `Aws object`

            Asserting party: the AWS account the organization is bound to.

            - `type: optional "aws"`

              default: aws

            - `account_id: string`

            - `signed_principal: string`

              The AWS-signed ARN of the IAM principal that requested the token.

          - `Azure object`

            Asserting party: the Azure subscription the organization is bound to.

            - `type: optional "azure"`

              default: azure

            - `subscription_id: string`

          - `Gcp object`

            Asserting party: the GCP project the organization is bound to.

            - `type: optional "gcp"`

              default: gcp

            - `project_number: string`

          - `Oidc object`

            Asserting party: a customer-registered OIDC federation issuer.

            - `type: optional "oidc"`

              default: oidc

            - `issuer: optional string or null`

              The federation issuer's URL. Null when the presented credential failed verification.

        - `ip_address: optional string or null`

        - `subject: optional string or null`

          The provider's verified identifier for the caller; its form depends on the provider.

        - `user_agent: optional string or null`

      - `AttestedDeviceActor object`

        An attested mobile device authenticated via Apple App Attest.

        - `type: optional "attested_device_actor"`

          default: attested_device_actor

        - `external_client_id: string`

        - `kid_hash: string`

        - `ip_address: optional string or null`

        - `user_agent: optional string or null`

    - `id: optional string`

      Unique identifier for the activity e.g. 'activity_abcd1234'

    - `created_at: optional string`

      When this activity occurred.

      format: date-time

    - `organization_id: optional string or null`

      Organization ID this activity is associated with

    - `organization_uuid: optional string or null`

      Organization UUID where the activity occurred. Null when the activity is not tied to an organization (for example, login and logout events or calls to the Compliance API).

  - `OrgSSOConnectionActivated object`

    Organization SSO connection was activated.

    - `type: optional "org_sso_connection_activated"`

      default: org_sso_connection_activated

    - `actor: APIActor or UserActor or UnauthenticatedUserActor or 9 more`

      - `APIActor object`

        - `type: optional "api_actor"`

          default: api_actor

        - `api_key_id: string`

        - `ip_address: string`

        - `user_agent: string`

      - `UserActor object`

        - `type: optional "user_actor"`

          default: user_actor

        - `email_address: string`

          format: email

        - `ip_address: string`

        - `user_agent: string`

        - `user_id: string`

      - `UnauthenticatedUserActor object`

        - `type: optional "unauthenticated_user_actor"`

          default: unauthenticated_user_actor

        - `ip_address: string`

        - `user_agent: string`

        - `unauthenticated_email_address: optional string or null`

          format: email

      - `AnthropicActor object`

        - `type: optional "anthropic_actor"`

          default: anthropic_actor

        - `email_address: optional string or null`

          format: email

      - `SystemActor object`

        Automated background processing performed by Anthropic systems, acting
        without a user or customer credential.

        - `type: optional "system_actor"`

          default: system_actor

        - `service: optional string or null`

          Name of the automated process that performed the action, when known.

      - `AgentActor object`

        An agent acting under its own identity rather than a user's.

        - `type: optional "agent_actor"`

          default: agent_actor

        - `agent_id: string`

          The agent's ID, such as "cagt_01HX...".

      - `AdminAPIKeyActor object`

        - `type: optional "admin_api_key_actor"`

          default: admin_api_key_actor

        - `admin_api_key_id: string`

        - `ip_address: string`

        - `user_agent: string`

      - `ServiceAccountActor object`

        - `type: optional "service_account_actor"`

          default: service_account_actor

        - `ip_address: string`

        - `service_account_id: string`

        - `user_agent: string`

      - `ScimDirectorySyncActor object`

        - `type: optional "scim_directory_sync_actor"`

          default: scim_directory_sync_actor

        - `directory_id: string`

        - `workos_event_id: string`

        - `idp_connection_type: optional string or null`

      - `FederatedIdentityActor object`

        A federated external workload authenticated via a verified OIDC token.

        Carries the verified issuer, subject, and audience claims from the
        presented JWT.

        - `type: optional "federated_identity_actor"`

          default: federated_identity_actor

        - `issuer: string`

        - `subject: string`

        - `audience: optional array of string`

        - `ip_address: optional string or null`

        - `user_agent: optional string or null`

      - `FederatedActor object`

        An external identity asserted by a trusted provider — a cloud-provider
        gateway or a customer-registered federation issuer — acting without an
        Anthropic-provisioned account or service account.

        - `type: optional "federated_actor"`

          default: federated_actor

        - `provider: Aws or Azure or Gcp or Oidc`

          - `Aws object`

            Asserting party: the AWS account the organization is bound to.

            - `type: optional "aws"`

              default: aws

            - `account_id: string`

            - `signed_principal: string`

              The AWS-signed ARN of the IAM principal that requested the token.

          - `Azure object`

            Asserting party: the Azure subscription the organization is bound to.

            - `type: optional "azure"`

              default: azure

            - `subscription_id: string`

          - `Gcp object`

            Asserting party: the GCP project the organization is bound to.

            - `type: optional "gcp"`

              default: gcp

            - `project_number: string`

          - `Oidc object`

            Asserting party: a customer-registered OIDC federation issuer.

            - `type: optional "oidc"`

              default: oidc

            - `issuer: optional string or null`

              The federation issuer's URL. Null when the presented credential failed verification.

        - `ip_address: optional string or null`

        - `subject: optional string or null`

          The provider's verified identifier for the caller; its form depends on the provider.

        - `user_agent: optional string or null`

      - `AttestedDeviceActor object`

        An attested mobile device authenticated via Apple App Attest.

        - `type: optional "attested_device_actor"`

          default: attested_device_actor

        - `external_client_id: string`

        - `kid_hash: string`

        - `ip_address: optional string or null`

        - `user_agent: optional string or null`

    - `id: optional string`

      Unique identifier for the activity e.g. 'activity_abcd1234'

    - `connection_id: optional string or null`

      Identifier of the SSO connection that was activated.

    - `connection_type: optional string or null`

      The type of SSO connection that was activated, e.g. "OktaSAML" or "GenericOIDC".

    - `created_at: optional string`

      When this activity occurred.

      format: date-time

    - `organization_id: optional string or null`

      Organization ID this activity is associated with

    - `organization_uuid: optional string or null`

      Organization UUID where the activity occurred. Null when the activity is not tied to an organization (for example, login and logout events or calls to the Compliance API).

  - `OrgSSOConnectionDeactivated object`

    Organization SSO connection was deactivated.

    - `type: optional "org_sso_connection_deactivated"`

      default: org_sso_connection_deactivated

    - `actor: APIActor or UserActor or UnauthenticatedUserActor or 9 more`

      - `APIActor object`

        - `type: optional "api_actor"`

          default: api_actor

        - `api_key_id: string`

        - `ip_address: string`

        - `user_agent: string`

      - `UserActor object`

        - `type: optional "user_actor"`

          default: user_actor

        - `email_address: string`

          format: email

        - `ip_address: string`

        - `user_agent: string`

        - `user_id: string`

      - `UnauthenticatedUserActor object`

        - `type: optional "unauthenticated_user_actor"`

          default: unauthenticated_user_actor

        - `ip_address: string`

        - `user_agent: string`

        - `unauthenticated_email_address: optional string or null`

          format: email

      - `AnthropicActor object`

        - `type: optional "anthropic_actor"`

          default: anthropic_actor

        - `email_address: optional string or null`

          format: email

      - `SystemActor object`

        Automated background processing performed by Anthropic systems, acting
        without a user or customer credential.

        - `type: optional "system_actor"`

          default: system_actor

        - `service: optional string or null`

          Name of the automated process that performed the action, when known.

      - `AgentActor object`

        An agent acting under its own identity rather than a user's.

        - `type: optional "agent_actor"`

          default: agent_actor

        - `agent_id: string`

          The agent's ID, such as "cagt_01HX...".

      - `AdminAPIKeyActor object`

        - `type: optional "admin_api_key_actor"`

          default: admin_api_key_actor

        - `admin_api_key_id: string`

        - `ip_address: string`

        - `user_agent: string`

      - `ServiceAccountActor object`

        - `type: optional "service_account_actor"`

          default: service_account_actor

        - `ip_address: string`

        - `service_account_id: string`

        - `user_agent: string`

      - `ScimDirectorySyncActor object`

        - `type: optional "scim_directory_sync_actor"`

          default: scim_directory_sync_actor

        - `directory_id: string`

        - `workos_event_id: string`

        - `idp_connection_type: optional string or null`

      - `FederatedIdentityActor object`

        A federated external workload authenticated via a verified OIDC token.

        Carries the verified issuer, subject, and audience claims from the
        presented JWT.

        - `type: optional "federated_identity_actor"`

          default: federated_identity_actor

        - `issuer: string`

        - `subject: string`

        - `audience: optional array of string`

        - `ip_address: optional string or null`

        - `user_agent: optional string or null`

      - `FederatedActor object`

        An external identity asserted by a trusted provider — a cloud-provider
        gateway or a customer-registered federation issuer — acting without an
        Anthropic-provisioned account or service account.

        - `type: optional "federated_actor"`

          default: federated_actor

        - `provider: Aws or Azure or Gcp or Oidc`

          - `Aws object`

            Asserting party: the AWS account the organization is bound to.

            - `type: optional "aws"`

              default: aws

            - `account_id: string`

            - `signed_principal: string`

              The AWS-signed ARN of the IAM principal that requested the token.

          - `Azure object`

            Asserting party: the Azure subscription the organization is bound to.

            - `type: optional "azure"`

              default: azure

            - `subscription_id: string`

          - `Gcp object`

            Asserting party: the GCP project the organization is bound to.

            - `type: optional "gcp"`

              default: gcp

            - `project_number: string`

          - `Oidc object`

            Asserting party: a customer-registered OIDC federation issuer.

            - `type: optional "oidc"`

              default: oidc

            - `issuer: optional string or null`

              The federation issuer's URL. Null when the presented credential failed verification.

        - `ip_address: optional string or null`

        - `subject: optional string or null`

          The provider's verified identifier for the caller; its form depends on the provider.

        - `user_agent: optional string or null`

      - `AttestedDeviceActor object`

        An attested mobile device authenticated via Apple App Attest.

        - `type: optional "attested_device_actor"`

          default: attested_device_actor

        - `external_client_id: string`

        - `kid_hash: string`

        - `ip_address: optional string or null`

        - `user_agent: optional string or null`

    - `id: optional string`

      Unique identifier for the activity e.g. 'activity_abcd1234'

    - `connection_id: optional string or null`

      Identifier of the SSO connection that was deactivated.

    - `created_at: optional string`

      When this activity occurred.

      format: date-time

    - `organization_id: optional string or null`

      Organization ID this activity is associated with

    - `organization_uuid: optional string or null`

      Organization UUID where the activity occurred. Null when the activity is not tied to an organization (for example, login and logout events or calls to the Compliance API).

  - `OrgSSOConnectionDeleted object`

    Organization SSO connection was deleted.

    - `type: optional "org_sso_connection_deleted"`

      default: org_sso_connection_deleted

    - `actor: APIActor or UserActor or UnauthenticatedUserActor or 9 more`

      - `APIActor object`

        - `type: optional "api_actor"`

          default: api_actor

        - `api_key_id: string`

        - `ip_address: string`

        - `user_agent: string`

      - `UserActor object`

        - `type: optional "user_actor"`

          default: user_actor

        - `email_address: string`

          format: email

        - `ip_address: string`

        - `user_agent: string`

        - `user_id: string`

      - `UnauthenticatedUserActor object`

        - `type: optional "unauthenticated_user_actor"`

          default: unauthenticated_user_actor

        - `ip_address: string`

        - `user_agent: string`

        - `unauthenticated_email_address: optional string or null`

          format: email

      - `AnthropicActor object`

        - `type: optional "anthropic_actor"`

          default: anthropic_actor

        - `email_address: optional string or null`

          format: email

      - `SystemActor object`

        Automated background processing performed by Anthropic systems, acting
        without a user or customer credential.

        - `type: optional "system_actor"`

          default: system_actor

        - `service: optional string or null`

          Name of the automated process that performed the action, when known.

      - `AgentActor object`

        An agent acting under its own identity rather than a user's.

        - `type: optional "agent_actor"`

          default: agent_actor

        - `agent_id: string`

          The agent's ID, such as "cagt_01HX...".

      - `AdminAPIKeyActor object`

        - `type: optional "admin_api_key_actor"`

          default: admin_api_key_actor

        - `admin_api_key_id: string`

        - `ip_address: string`

        - `user_agent: string`

      - `ServiceAccountActor object`

        - `type: optional "service_account_actor"`

          default: service_account_actor

        - `ip_address: string`

        - `service_account_id: string`

        - `user_agent: string`

      - `ScimDirectorySyncActor object`

        - `type: optional "scim_directory_sync_actor"`

          default: scim_directory_sync_actor

        - `directory_id: string`

        - `workos_event_id: string`

        - `idp_connection_type: optional string or null`

      - `FederatedIdentityActor object`

        A federated external workload authenticated via a verified OIDC token.

        Carries the verified issuer, subject, and audience claims from the
        presented JWT.

        - `type: optional "federated_identity_actor"`

          default: federated_identity_actor

        - `issuer: string`

        - `subject: string`

        - `audience: optional array of string`

        - `ip_address: optional string or null`

        - `user_agent: optional string or null`

      - `FederatedActor object`

        An external identity asserted by a trusted provider — a cloud-provider
        gateway or a customer-registered federation issuer — acting without an
        Anthropic-provisioned account or service account.

        - `type: optional "federated_actor"`

          default: federated_actor

        - `provider: Aws or Azure or Gcp or Oidc`

          - `Aws object`

            Asserting party: the AWS account the organization is bound to.

            - `type: optional "aws"`

              default: aws

            - `account_id: string`

            - `signed_principal: string`

              The AWS-signed ARN of the IAM principal that requested the token.

          - `Azure object`

            Asserting party: the Azure subscription the organization is bound to.

            - `type: optional "azure"`

              default: azure

            - `subscription_id: string`

          - `Gcp object`

            Asserting party: the GCP project the organization is bound to.

            - `type: optional "gcp"`

              default: gcp

            - `project_number: string`

          - `Oidc object`

            Asserting party: a customer-registered OIDC federation issuer.

            - `type: optional "oidc"`

              default: oidc

            - `issuer: optional string or null`

              The federation issuer's URL. Null when the presented credential failed verification.

        - `ip_address: optional string or null`

        - `subject: optional string or null`

          The provider's verified identifier for the caller; its form depends on the provider.

        - `user_agent: optional string or null`

      - `AttestedDeviceActor object`

        An attested mobile device authenticated via Apple App Attest.

        - `type: optional "attested_device_actor"`

          default: attested_device_actor

        - `external_client_id: string`

        - `kid_hash: string`

        - `ip_address: optional string or null`

        - `user_agent: optional string or null`

    - `id: optional string`

      Unique identifier for the activity e.g. 'activity_abcd1234'

    - `connection_id: optional string or null`

      Identifier of the SSO connection that was deleted.

    - `created_at: optional string`

      When this activity occurred.

      format: date-time

    - `organization_id: optional string or null`

      Organization ID this activity is associated with

    - `organization_uuid: optional string or null`

      Organization UUID where the activity occurred. Null when the activity is not tied to an organization (for example, login and logout events or calls to the Compliance API).

  - `OrgSSOGroupRoleMappingsUpdated object`

    Organization SSO group role mappings were updated.

    - `type: optional "org_sso_group_role_mappings_updated"`

      default: org_sso_group_role_mappings_updated

    - `actor: APIActor or UserActor or UnauthenticatedUserActor or 9 more`

      - `APIActor object`

        - `type: optional "api_actor"`

          default: api_actor

        - `api_key_id: string`

        - `ip_address: string`

        - `user_agent: string`

      - `UserActor object`

        - `type: optional "user_actor"`

          default: user_actor

        - `email_address: string`

          format: email

        - `ip_address: string`

        - `user_agent: string`

        - `user_id: string`

      - `UnauthenticatedUserActor object`

        - `type: optional "unauthenticated_user_actor"`

          default: unauthenticated_user_actor

        - `ip_address: string`

        - `user_agent: string`

        - `unauthenticated_email_address: optional string or null`

          format: email

      - `AnthropicActor object`

        - `type: optional "anthropic_actor"`

          default: anthropic_actor

        - `email_address: optional string or null`

          format: email

      - `SystemActor object`

        Automated background processing performed by Anthropic systems, acting
        without a user or customer credential.

        - `type: optional "system_actor"`

          default: system_actor

        - `service: optional string or null`

          Name of the automated process that performed the action, when known.

      - `AgentActor object`

        An agent acting under its own identity rather than a user's.

        - `type: optional "agent_actor"`

          default: agent_actor

        - `agent_id: string`

          The agent's ID, such as "cagt_01HX...".

      - `AdminAPIKeyActor object`

        - `type: optional "admin_api_key_actor"`

          default: admin_api_key_actor

        - `admin_api_key_id: string`

        - `ip_address: string`

        - `user_agent: string`

      - `ServiceAccountActor object`

        - `type: optional "service_account_actor"`

          default: service_account_actor

        - `ip_address: string`

        - `service_account_id: string`

        - `user_agent: string`

      - `ScimDirectorySyncActor object`

        - `type: optional "scim_directory_sync_actor"`

          default: scim_directory_sync_actor

        - `directory_id: string`

        - `workos_event_id: string`

        - `idp_connection_type: optional string or null`

      - `FederatedIdentityActor object`

        A federated external workload authenticated via a verified OIDC token.

        Carries the verified issuer, subject, and audience claims from the
        presented JWT.

        - `type: optional "federated_identity_actor"`

          default: federated_identity_actor

        - `issuer: string`

        - `subject: string`

        - `audience: optional array of string`

        - `ip_address: optional string or null`

        - `user_agent: optional string or null`

      - `FederatedActor object`

        An external identity asserted by a trusted provider — a cloud-provider
        gateway or a customer-registered federation issuer — acting without an
        Anthropic-provisioned account or service account.

        - `type: optional "federated_actor"`

          default: federated_actor

        - `provider: Aws or Azure or Gcp or Oidc`

          - `Aws object`

            Asserting party: the AWS account the organization is bound to.

            - `type: optional "aws"`

              default: aws

            - `account_id: string`

            - `signed_principal: string`

              The AWS-signed ARN of the IAM principal that requested the token.

          - `Azure object`

            Asserting party: the Azure subscription the organization is bound to.

            - `type: optional "azure"`

              default: azure

            - `subscription_id: string`

          - `Gcp object`

            Asserting party: the GCP project the organization is bound to.

            - `type: optional "gcp"`

              default: gcp

            - `project_number: string`

          - `Oidc object`

            Asserting party: a customer-registered OIDC federation issuer.

            - `type: optional "oidc"`

              default: oidc

            - `issuer: optional string or null`

              The federation issuer's URL. Null when the presented credential failed verification.

        - `ip_address: optional string or null`

        - `subject: optional string or null`

          The provider's verified identifier for the caller; its form depends on the provider.

        - `user_agent: optional string or null`

      - `AttestedDeviceActor object`

        An attested mobile device authenticated via Apple App Attest.

        - `type: optional "attested_device_actor"`

          default: attested_device_actor

        - `external_client_id: string`

        - `kid_hash: string`

        - `ip_address: optional string or null`

        - `user_agent: optional string or null`

    - `id: optional string`

      Unique identifier for the activity e.g. 'activity_abcd1234'

    - `created_at: optional string`

      When this activity occurred.

      format: date-time

    - `organization_id: optional string or null`

      Organization ID this activity is associated with

    - `organization_uuid: optional string or null`

      Organization UUID where the activity occurred. Null when the activity is not tied to an organization (for example, login and logout events or calls to the Compliance API).

  - `OrgSSOProvisioningModeChanged object`

    Organization SSO provisioning mode was changed.

    - `type: optional "org_sso_provisioning_mode_changed"`

      default: org_sso_provisioning_mode_changed

    - `actor: APIActor or UserActor or UnauthenticatedUserActor or 9 more`

      - `APIActor object`

        - `type: optional "api_actor"`

          default: api_actor

        - `api_key_id: string`

        - `ip_address: string`

        - `user_agent: string`

      - `UserActor object`

        - `type: optional "user_actor"`

          default: user_actor

        - `email_address: string`

          format: email

        - `ip_address: string`

        - `user_agent: string`

        - `user_id: string`

      - `UnauthenticatedUserActor object`

        - `type: optional "unauthenticated_user_actor"`

          default: unauthenticated_user_actor

        - `ip_address: string`

        - `user_agent: string`

        - `unauthenticated_email_address: optional string or null`

          format: email

      - `AnthropicActor object`

        - `type: optional "anthropic_actor"`

          default: anthropic_actor

        - `email_address: optional string or null`

          format: email

      - `SystemActor object`

        Automated background processing performed by Anthropic systems, acting
        without a user or customer credential.

        - `type: optional "system_actor"`

          default: system_actor

        - `service: optional string or null`

          Name of the automated process that performed the action, when known.

      - `AgentActor object`

        An agent acting under its own identity rather than a user's.

        - `type: optional "agent_actor"`

          default: agent_actor

        - `agent_id: string`

          The agent's ID, such as "cagt_01HX...".

      - `AdminAPIKeyActor object`

        - `type: optional "admin_api_key_actor"`

          default: admin_api_key_actor

        - `admin_api_key_id: string`

        - `ip_address: string`

        - `user_agent: string`

      - `ServiceAccountActor object`

        - `type: optional "service_account_actor"`

          default: service_account_actor

        - `ip_address: string`

        - `service_account_id: string`

        - `user_agent: string`

      - `ScimDirectorySyncActor object`

        - `type: optional "scim_directory_sync_actor"`

          default: scim_directory_sync_actor

        - `directory_id: string`

        - `workos_event_id: string`

        - `idp_connection_type: optional string or null`

      - `FederatedIdentityActor object`

        A federated external workload authenticated via a verified OIDC token.

        Carries the verified issuer, subject, and audience claims from the
        presented JWT.

        - `type: optional "federated_identity_actor"`

          default: federated_identity_actor

        - `issuer: string`

        - `subject: string`

        - `audience: optional array of string`

        - `ip_address: optional string or null`

        - `user_agent: optional string or null`

      - `FederatedActor object`

        An external identity asserted by a trusted provider — a cloud-provider
        gateway or a customer-registered federation issuer — acting without an
        Anthropic-provisioned account or service account.

        - `type: optional "federated_actor"`

          default: federated_actor

        - `provider: Aws or Azure or Gcp or Oidc`

          - `Aws object`

            Asserting party: the AWS account the organization is bound to.

            - `type: optional "aws"`

              default: aws

            - `account_id: string`

            - `signed_principal: string`

              The AWS-signed ARN of the IAM principal that requested the token.

          - `Azure object`

            Asserting party: the Azure subscription the organization is bound to.

            - `type: optional "azure"`

              default: azure

            - `subscription_id: string`

          - `Gcp object`

            Asserting party: the GCP project the organization is bound to.

            - `type: optional "gcp"`

              default: gcp

            - `project_number: string`

          - `Oidc object`

            Asserting party: a customer-registered OIDC federation issuer.

            - `type: optional "oidc"`

              default: oidc

            - `issuer: optional string or null`

              The federation issuer's URL. Null when the presented credential failed verification.

        - `ip_address: optional string or null`

        - `subject: optional string or null`

          The provider's verified identifier for the caller; its form depends on the provider.

        - `user_agent: optional string or null`

      - `AttestedDeviceActor object`

        An attested mobile device authenticated via Apple App Attest.

        - `type: optional "attested_device_actor"`

          default: attested_device_actor

        - `external_client_id: string`

        - `kid_hash: string`

        - `ip_address: optional string or null`

        - `user_agent: optional string or null`

    - `id: optional string`

      Unique identifier for the activity e.g. 'activity_abcd1234'

    - `created_at: optional string`

      When this activity occurred.

      format: date-time

    - `new_mode: optional string or null`

      The SSO provisioning mode after this change, e.g. "LOGIN_ONLY", "JIT_PERMISSIVE", "JIT_ADVANCED", "SCIM_PERMISSIVE", or "SCIM_ADVANCED".

    - `organization_id: optional string or null`

      Organization ID this activity is associated with

    - `organization_uuid: optional string or null`

      Organization UUID where the activity occurred. Null when the activity is not tied to an organization (for example, login and logout events or calls to the Compliance API).

    - `previous_mode: optional string or null`

      The SSO provisioning mode before this change, e.g. "LOGIN_ONLY", "JIT_PERMISSIVE", "JIT_ADVANCED", "SCIM_PERMISSIVE", or "SCIM_ADVANCED".

  - `OrgSSOScimWelcomeEmailToggled object`

    Organization SCIM-provisioned welcome email was toggled.

    - `type: optional "org_sso_scim_welcome_email_toggled"`

      default: org_sso_scim_welcome_email_toggled

    - `actor: APIActor or UserActor or UnauthenticatedUserActor or 9 more`

      - `APIActor object`

        - `type: optional "api_actor"`

          default: api_actor

        - `api_key_id: string`

        - `ip_address: string`

        - `user_agent: string`

      - `UserActor object`

        - `type: optional "user_actor"`

          default: user_actor

        - `email_address: string`

          format: email

        - `ip_address: string`

        - `user_agent: string`

        - `user_id: string`

      - `UnauthenticatedUserActor object`

        - `type: optional "unauthenticated_user_actor"`

          default: unauthenticated_user_actor

        - `ip_address: string`

        - `user_agent: string`

        - `unauthenticated_email_address: optional string or null`

          format: email

      - `AnthropicActor object`

        - `type: optional "anthropic_actor"`

          default: anthropic_actor

        - `email_address: optional string or null`

          format: email

      - `SystemActor object`

        Automated background processing performed by Anthropic systems, acting
        without a user or customer credential.

        - `type: optional "system_actor"`

          default: system_actor

        - `service: optional string or null`

          Name of the automated process that performed the action, when known.

      - `AgentActor object`

        An agent acting under its own identity rather than a user's.

        - `type: optional "agent_actor"`

          default: agent_actor

        - `agent_id: string`

          The agent's ID, such as "cagt_01HX...".

      - `AdminAPIKeyActor object`

        - `type: optional "admin_api_key_actor"`

          default: admin_api_key_actor

        - `admin_api_key_id: string`

        - `ip_address: string`

        - `user_agent: string`

      - `ServiceAccountActor object`

        - `type: optional "service_account_actor"`

          default: service_account_actor

        - `ip_address: string`

        - `service_account_id: string`

        - `user_agent: string`

      - `ScimDirectorySyncActor object`

        - `type: optional "scim_directory_sync_actor"`

          default: scim_directory_sync_actor

        - `directory_id: string`

        - `workos_event_id: string`

        - `idp_connection_type: optional string or null`

      - `FederatedIdentityActor object`

        A federated external workload authenticated via a verified OIDC token.

        Carries the verified issuer, subject, and audience claims from the
        presented JWT.

        - `type: optional "federated_identity_actor"`

          default: federated_identity_actor

        - `issuer: string`

        - `subject: string`

        - `audience: optional array of string`

        - `ip_address: optional string or null`

        - `user_agent: optional string or null`

      - `FederatedActor object`

        An external identity asserted by a trusted provider — a cloud-provider
        gateway or a customer-registered federation issuer — acting without an
        Anthropic-provisioned account or service account.

        - `type: optional "federated_actor"`

          default: federated_actor

        - `provider: Aws or Azure or Gcp or Oidc`

          - `Aws object`

            Asserting party: the AWS account the organization is bound to.

            - `type: optional "aws"`

              default: aws

            - `account_id: string`

            - `signed_principal: string`

              The AWS-signed ARN of the IAM principal that requested the token.

          - `Azure object`

            Asserting party: the Azure subscription the organization is bound to.

            - `type: optional "azure"`

              default: azure

            - `subscription_id: string`

          - `Gcp object`

            Asserting party: the GCP project the organization is bound to.

            - `type: optional "gcp"`

              default: gcp

            - `project_number: string`

          - `Oidc object`

            Asserting party: a customer-registered OIDC federation issuer.

            - `type: optional "oidc"`

              default: oidc

            - `issuer: optional string or null`

              The federation issuer's URL. Null when the presented credential failed verification.

        - `ip_address: optional string or null`

        - `subject: optional string or null`

          The provider's verified identifier for the caller; its form depends on the provider.

        - `user_agent: optional string or null`

      - `AttestedDeviceActor object`

        An attested mobile device authenticated via Apple App Attest.

        - `type: optional "attested_device_actor"`

          default: attested_device_actor

        - `external_client_id: string`

        - `kid_hash: string`

        - `ip_address: optional string or null`

        - `user_agent: optional string or null`

    - `enabled: boolean`

      Whether the SCIM welcome email is enabled after this change.

    - `id: optional string`

      Unique identifier for the activity e.g. 'activity_abcd1234'

    - `created_at: optional string`

      When this activity occurred.

      format: date-time

    - `organization_id: optional string or null`

      Organization ID this activity is associated with

    - `organization_uuid: optional string or null`

      Organization UUID where the activity occurred. Null when the activity is not tied to an organization (for example, login and logout events or calls to the Compliance API).

    - `previous_enabled: optional boolean or null`

      Whether the SCIM welcome email was enabled before this change.

  - `OrgSSOSeatTierAssignmentToggled object`

    Organization SSO seat tier assignment was toggled.

    - `type: optional "org_sso_seat_tier_assignment_toggled"`

      default: org_sso_seat_tier_assignment_toggled

    - `actor: APIActor or UserActor or UnauthenticatedUserActor or 9 more`

      - `APIActor object`

        - `type: optional "api_actor"`

          default: api_actor

        - `api_key_id: string`

        - `ip_address: string`

        - `user_agent: string`

      - `UserActor object`

        - `type: optional "user_actor"`

          default: user_actor

        - `email_address: string`

          format: email

        - `ip_address: string`

        - `user_agent: string`

        - `user_id: string`

      - `UnauthenticatedUserActor object`

        - `type: optional "unauthenticated_user_actor"`

          default: unauthenticated_user_actor

        - `ip_address: string`

        - `user_agent: string`

        - `unauthenticated_email_address: optional string or null`

          format: email

      - `AnthropicActor object`

        - `type: optional "anthropic_actor"`

          default: anthropic_actor

        - `email_address: optional string or null`

          format: email

      - `SystemActor object`

        Automated background processing performed by Anthropic systems, acting
        without a user or customer credential.

        - `type: optional "system_actor"`

          default: system_actor

        - `service: optional string or null`

          Name of the automated process that performed the action, when known.

      - `AgentActor object`

        An agent acting under its own identity rather than a user's.

        - `type: optional "agent_actor"`

          default: agent_actor

        - `agent_id: string`

          The agent's ID, such as "cagt_01HX...".

      - `AdminAPIKeyActor object`

        - `type: optional "admin_api_key_actor"`

          default: admin_api_key_actor

        - `admin_api_key_id: string`

        - `ip_address: string`

        - `user_agent: string`

      - `ServiceAccountActor object`

        - `type: optional "service_account_actor"`

          default: service_account_actor

        - `ip_address: string`

        - `service_account_id: string`

        - `user_agent: string`

      - `ScimDirectorySyncActor object`

        - `type: optional "scim_directory_sync_actor"`

          default: scim_directory_sync_actor

        - `directory_id: string`

        - `workos_event_id: string`

        - `idp_connection_type: optional string or null`

      - `FederatedIdentityActor object`

        A federated external workload authenticated via a verified OIDC token.

        Carries the verified issuer, subject, and audience claims from the
        presented JWT.

        - `type: optional "federated_identity_actor"`

          default: federated_identity_actor

        - `issuer: string`

        - `subject: string`

        - `audience: optional array of string`

        - `ip_address: optional string or null`

        - `user_agent: optional string or null`

      - `FederatedActor object`

        An external identity asserted by a trusted provider — a cloud-provider
        gateway or a customer-registered federation issuer — acting without an
        Anthropic-provisioned account or service account.

        - `type: optional "federated_actor"`

          default: federated_actor

        - `provider: Aws or Azure or Gcp or Oidc`

          - `Aws object`

            Asserting party: the AWS account the organization is bound to.

            - `type: optional "aws"`

              default: aws

            - `account_id: string`

            - `signed_principal: string`

              The AWS-signed ARN of the IAM principal that requested the token.

          - `Azure object`

            Asserting party: the Azure subscription the organization is bound to.

            - `type: optional "azure"`

              default: azure

            - `subscription_id: string`

          - `Gcp object`

            Asserting party: the GCP project the organization is bound to.

            - `type: optional "gcp"`

              default: gcp

            - `project_number: string`

          - `Oidc object`

            Asserting party: a customer-registered OIDC federation issuer.

            - `type: optional "oidc"`

              default: oidc

            - `issuer: optional string or null`

              The federation issuer's URL. Null when the presented credential failed verification.

        - `ip_address: optional string or null`

        - `subject: optional string or null`

          The provider's verified identifier for the caller; its form depends on the provider.

        - `user_agent: optional string or null`

      - `AttestedDeviceActor object`

        An attested mobile device authenticated via Apple App Attest.

        - `type: optional "attested_device_actor"`

          default: attested_device_actor

        - `external_client_id: string`

        - `kid_hash: string`

        - `ip_address: optional string or null`

        - `user_agent: optional string or null`

    - `enabled: boolean`

      Whether SSO seat tier assignment is enabled after this change.

    - `id: optional string`

      Unique identifier for the activity e.g. 'activity_abcd1234'

    - `created_at: optional string`

      When this activity occurred.

      format: date-time

    - `organization_id: optional string or null`

      Organization ID this activity is associated with

    - `organization_uuid: optional string or null`

      Organization UUID where the activity occurred. Null when the activity is not tied to an organization (for example, login and logout events or calls to the Compliance API).

    - `previous_enabled: optional boolean or null`

      Whether SSO seat tier assignment was enabled before this change.

  - `OrgSSOSeatTierMappingsUpdated object`

    Organization SSO seat tier mappings were updated.

    - `type: optional "org_sso_seat_tier_mappings_updated"`

      default: org_sso_seat_tier_mappings_updated

    - `actor: APIActor or UserActor or UnauthenticatedUserActor or 9 more`

      - `APIActor object`

        - `type: optional "api_actor"`

          default: api_actor

        - `api_key_id: string`

        - `ip_address: string`

        - `user_agent: string`

      - `UserActor object`

        - `type: optional "user_actor"`

          default: user_actor

        - `email_address: string`

          format: email

        - `ip_address: string`

        - `user_agent: string`

        - `user_id: string`

      - `UnauthenticatedUserActor object`

        - `type: optional "unauthenticated_user_actor"`

          default: unauthenticated_user_actor

        - `ip_address: string`

        - `user_agent: string`

        - `unauthenticated_email_address: optional string or null`

          format: email

      - `AnthropicActor object`

        - `type: optional "anthropic_actor"`

          default: anthropic_actor

        - `email_address: optional string or null`

          format: email

      - `SystemActor object`

        Automated background processing performed by Anthropic systems, acting
        without a user or customer credential.

        - `type: optional "system_actor"`

          default: system_actor

        - `service: optional string or null`

          Name of the automated process that performed the action, when known.

      - `AgentActor object`

        An agent acting under its own identity rather than a user's.

        - `type: optional "agent_actor"`

          default: agent_actor

        - `agent_id: string`

          The agent's ID, such as "cagt_01HX...".

      - `AdminAPIKeyActor object`

        - `type: optional "admin_api_key_actor"`

          default: admin_api_key_actor

        - `admin_api_key_id: string`

        - `ip_address: string`

        - `user_agent: string`

      - `ServiceAccountActor object`

        - `type: optional "service_account_actor"`

          default: service_account_actor

        - `ip_address: string`

        - `service_account_id: string`

        - `user_agent: string`

      - `ScimDirectorySyncActor object`

        - `type: optional "scim_directory_sync_actor"`

          default: scim_directory_sync_actor

        - `directory_id: string`

        - `workos_event_id: string`

        - `idp_connection_type: optional string or null`

      - `FederatedIdentityActor object`

        A federated external workload authenticated via a verified OIDC token.

        Carries the verified issuer, subject, and audience claims from the
        presented JWT.

        - `type: optional "federated_identity_actor"`

          default: federated_identity_actor

        - `issuer: string`

        - `subject: string`

        - `audience: optional array of string`

        - `ip_address: optional string or null`

        - `user_agent: optional string or null`

      - `FederatedActor object`

        An external identity asserted by a trusted provider — a cloud-provider
        gateway or a customer-registered federation issuer — acting without an
        Anthropic-provisioned account or service account.

        - `type: optional "federated_actor"`

          default: federated_actor

        - `provider: Aws or Azure or Gcp or Oidc`

          - `Aws object`

            Asserting party: the AWS account the organization is bound to.

            - `type: optional "aws"`

              default: aws

            - `account_id: string`

            - `signed_principal: string`

              The AWS-signed ARN of the IAM principal that requested the token.

          - `Azure object`

            Asserting party: the Azure subscription the organization is bound to.

            - `type: optional "azure"`

              default: azure

            - `subscription_id: string`

          - `Gcp object`

            Asserting party: the GCP project the organization is bound to.

            - `type: optional "gcp"`

              default: gcp

            - `project_number: string`

          - `Oidc object`

            Asserting party: a customer-registered OIDC federation issuer.

            - `type: optional "oidc"`

              default: oidc

            - `issuer: optional string or null`

              The federation issuer's URL. Null when the presented credential failed verification.

        - `ip_address: optional string or null`

        - `subject: optional string or null`

          The provider's verified identifier for the caller; its form depends on the provider.

        - `user_agent: optional string or null`

      - `AttestedDeviceActor object`

        An attested mobile device authenticated via Apple App Attest.

        - `type: optional "attested_device_actor"`

          default: attested_device_actor

        - `external_client_id: string`

        - `kid_hash: string`

        - `ip_address: optional string or null`

        - `user_agent: optional string or null`

    - `id: optional string`

      Unique identifier for the activity e.g. 'activity_abcd1234'

    - `created_at: optional string`

      When this activity occurred.

      format: date-time

    - `current_mappings: optional array of object or null`

      Identity provider group to seat tier mappings after this change.

      - `idp_group_name: string`

        Name of the identity provider group.

      - `seat_tier: optional string or null`

        Seat tier assigned to members of the identity provider group, or null if the mapping assigns no seat.

    - `organization_id: optional string or null`

      Organization ID this activity is associated with

    - `organization_uuid: optional string or null`

      Organization UUID where the activity occurred. Null when the activity is not tied to an organization (for example, login and logout events or calls to the Compliance API).

    - `previous_mappings: optional array of object or null`

      Identity provider group to seat tier mappings before this change.

      - `idp_group_name: string`

        Name of the identity provider group.

      - `seat_tier: optional string or null`

        Seat tier assigned to members of the identity provider group, or null if the mapping assigns no seat.

  - `OrgSSOToggled object`

    Organization SSO was toggled on or off.

    - `type: optional "org_sso_toggled"`

      default: org_sso_toggled

    - `actor: APIActor or UserActor or UnauthenticatedUserActor or 9 more`

      - `APIActor object`

        - `type: optional "api_actor"`

          default: api_actor

        - `api_key_id: string`

        - `ip_address: string`

        - `user_agent: string`

      - `UserActor object`

        - `type: optional "user_actor"`

          default: user_actor

        - `email_address: string`

          format: email

        - `ip_address: string`

        - `user_agent: string`

        - `user_id: string`

      - `UnauthenticatedUserActor object`

        - `type: optional "unauthenticated_user_actor"`

          default: unauthenticated_user_actor

        - `ip_address: string`

        - `user_agent: string`

        - `unauthenticated_email_address: optional string or null`

          format: email

      - `AnthropicActor object`

        - `type: optional "anthropic_actor"`

          default: anthropic_actor

        - `email_address: optional string or null`

          format: email

      - `SystemActor object`

        Automated background processing performed by Anthropic systems, acting
        without a user or customer credential.

        - `type: optional "system_actor"`

          default: system_actor

        - `service: optional string or null`

          Name of the automated process that performed the action, when known.

      - `AgentActor object`

        An agent acting under its own identity rather than a user's.

        - `type: optional "agent_actor"`

          default: agent_actor

        - `agent_id: string`

          The agent's ID, such as "cagt_01HX...".

      - `AdminAPIKeyActor object`

        - `type: optional "admin_api_key_actor"`

          default: admin_api_key_actor

        - `admin_api_key_id: string`

        - `ip_address: string`

        - `user_agent: string`

      - `ServiceAccountActor object`

        - `type: optional "service_account_actor"`

          default: service_account_actor

        - `ip_address: string`

        - `service_account_id: string`

        - `user_agent: string`

      - `ScimDirectorySyncActor object`

        - `type: optional "scim_directory_sync_actor"`

          default: scim_directory_sync_actor

        - `directory_id: string`

        - `workos_event_id: string`

        - `idp_connection_type: optional string or null`

      - `FederatedIdentityActor object`

        A federated external workload authenticated via a verified OIDC token.

        Carries the verified issuer, subject, and audience claims from the
        presented JWT.

        - `type: optional "federated_identity_actor"`

          default: federated_identity_actor

        - `issuer: string`

        - `subject: string`

        - `audience: optional array of string`

        - `ip_address: optional string or null`

        - `user_agent: optional string or null`

      - `FederatedActor object`

        An external identity asserted by a trusted provider — a cloud-provider
        gateway or a customer-registered federation issuer — acting without an
        Anthropic-provisioned account or service account.

        - `type: optional "federated_actor"`

          default: federated_actor

        - `provider: Aws or Azure or Gcp or Oidc`

          - `Aws object`

            Asserting party: the AWS account the organization is bound to.

            - `type: optional "aws"`

              default: aws

            - `account_id: string`

            - `signed_principal: string`

              The AWS-signed ARN of the IAM principal that requested the token.

          - `Azure object`

            Asserting party: the Azure subscription the organization is bound to.

            - `type: optional "azure"`

              default: azure

            - `subscription_id: string`

          - `Gcp object`

            Asserting party: the GCP project the organization is bound to.

            - `type: optional "gcp"`

              default: gcp

            - `project_number: string`

          - `Oidc object`

            Asserting party: a customer-registered OIDC federation issuer.

            - `type: optional "oidc"`

              default: oidc

            - `issuer: optional string or null`

              The federation issuer's URL. Null when the presented credential failed verification.

        - `ip_address: optional string or null`

        - `subject: optional string or null`

          The provider's verified identifier for the caller; its form depends on the provider.

        - `user_agent: optional string or null`

      - `AttestedDeviceActor object`

        An attested mobile device authenticated via Apple App Attest.

        - `type: optional "attested_device_actor"`

          default: attested_device_actor

        - `external_client_id: string`

        - `kid_hash: string`

        - `ip_address: optional string or null`

        - `user_agent: optional string or null`

    - `enabled: boolean`

      Whether SSO login is enforced after this change.

    - `id: optional string`

      Unique identifier for the activity e.g. 'activity_abcd1234'

    - `created_at: optional string`

      When this activity occurred.

      format: date-time

    - `organization_id: optional string or null`

      Organization ID this activity is associated with

    - `organization_uuid: optional string or null`

      Organization UUID where the activity occurred. Null when the activity is not tied to an organization (for example, login and logout events or calls to the Compliance API).

  - `OrgSecurityControlAttestationUpdated object`

    The organization's attestation for a security control was recorded, changed, renewed or cleared by an administrator, or was ended automatically.

    - `type: optional "org_security_control_attestation_updated"`

      default: org_security_control_attestation_updated

    - `action: "attested" or "changed" or "cleared" or 3 more`

      What happened to the attestation.

      - `"attested"`

        An administrator recorded an attestation for a control that had none.

      - `"changed"`

        An administrator replaced the attestation, either with another status or, when `status` and `previous_status` are equal, with the same status, as with `renewed`.

      - `"cleared"`

        An administrator removed the attestation.

      - `"lapsed"`

        The attestation was ended automatically, not by an administrator. This activity can be later than the change that ended the attestation, and a change that could end an attestation was not always followed by this activity.

      - `"renewed"`

        An administrator saved the attestation again with the same status. Such a save can also be recorded as `changed`.

      - `"unspecified"`

        Not used. No activity is recorded with this value.

    - `actor: APIActor or UserActor or UnauthenticatedUserActor or 9 more`

      - `APIActor object`

        - `type: optional "api_actor"`

          default: api_actor

        - `api_key_id: string`

        - `ip_address: string`

        - `user_agent: string`

      - `UserActor object`

        - `type: optional "user_actor"`

          default: user_actor

        - `email_address: string`

          format: email

        - `ip_address: string`

        - `user_agent: string`

        - `user_id: string`

      - `UnauthenticatedUserActor object`

        - `type: optional "unauthenticated_user_actor"`

          default: unauthenticated_user_actor

        - `ip_address: string`

        - `user_agent: string`

        - `unauthenticated_email_address: optional string or null`

          format: email

      - `AnthropicActor object`

        - `type: optional "anthropic_actor"`

          default: anthropic_actor

        - `email_address: optional string or null`

          format: email

      - `SystemActor object`

        Automated background processing performed by Anthropic systems, acting
        without a user or customer credential.

        - `type: optional "system_actor"`

          default: system_actor

        - `service: optional string or null`

          Name of the automated process that performed the action, when known.

      - `AgentActor object`

        An agent acting under its own identity rather than a user's.

        - `type: optional "agent_actor"`

          default: agent_actor

        - `agent_id: string`

          The agent's ID, such as "cagt_01HX...".

      - `AdminAPIKeyActor object`

        - `type: optional "admin_api_key_actor"`

          default: admin_api_key_actor

        - `admin_api_key_id: string`

        - `ip_address: string`

        - `user_agent: string`

      - `ServiceAccountActor object`

        - `type: optional "service_account_actor"`

          default: service_account_actor

        - `ip_address: string`

        - `service_account_id: string`

        - `user_agent: string`

      - `ScimDirectorySyncActor object`

        - `type: optional "scim_directory_sync_actor"`

          default: scim_directory_sync_actor

        - `directory_id: string`

        - `workos_event_id: string`

        - `idp_connection_type: optional string or null`

      - `FederatedIdentityActor object`

        A federated external workload authenticated via a verified OIDC token.

        Carries the verified issuer, subject, and audience claims from the
        presented JWT.

        - `type: optional "federated_identity_actor"`

          default: federated_identity_actor

        - `issuer: string`

        - `subject: string`

        - `audience: optional array of string`

        - `ip_address: optional string or null`

        - `user_agent: optional string or null`

      - `FederatedActor object`

        An external identity asserted by a trusted provider — a cloud-provider
        gateway or a customer-registered federation issuer — acting without an
        Anthropic-provisioned account or service account.

        - `type: optional "federated_actor"`

          default: federated_actor

        - `provider: Aws or Azure or Gcp or Oidc`

          - `Aws object`

            Asserting party: the AWS account the organization is bound to.

            - `type: optional "aws"`

              default: aws

            - `account_id: string`

            - `signed_principal: string`

              The AWS-signed ARN of the IAM principal that requested the token.

          - `Azure object`

            Asserting party: the Azure subscription the organization is bound to.

            - `type: optional "azure"`

              default: azure

            - `subscription_id: string`

          - `Gcp object`

            Asserting party: the GCP project the organization is bound to.

            - `type: optional "gcp"`

              default: gcp

            - `project_number: string`

          - `Oidc object`

            Asserting party: a customer-registered OIDC federation issuer.

            - `type: optional "oidc"`

              default: oidc

            - `issuer: optional string or null`

              The federation issuer's URL. Null when the presented credential failed verification.

        - `ip_address: optional string or null`

        - `subject: optional string or null`

          The provider's verified identifier for the caller; its form depends on the provider.

        - `user_agent: optional string or null`

      - `AttestedDeviceActor object`

        An attested mobile device authenticated via Apple App Attest.

        - `type: optional "attested_device_actor"`

          default: attested_device_actor

        - `external_client_id: string`

        - `kid_hash: string`

        - `ip_address: optional string or null`

        - `user_agent: optional string or null`

    - `control: string`

      The identifier of the security control the attestation applies to, for example "oauth_conditional_access".

    - `id: optional string`

      Unique identifier for the activity e.g. 'activity_abcd1234'

    - `created_at: optional string`

      When this activity occurred.

      format: date-time

    - `organization_id: optional string or null`

      Organization ID this activity is associated with

    - `organization_uuid: optional string or null`

      Organization UUID where the activity occurred. Null when the activity is not tied to an organization (for example, login and logout events or calls to the Compliance API).

    - `previous_status: optional "accepted_risk" or "completed" or "control_failed" or "unspecified" or null`

      The status before this change; absent when action is "attested".

      - `"accepted_risk"`

        An administrator attested that the organization accepts the risk of not meeting the control.

      - `"completed"`

        An administrator attested that the organization meets the control.

      - `"control_failed"`

        An administrator attested that the organization does not meet the control.

      - `"unspecified"`

        Not used. No activity is recorded with this value.

    - `review_date: optional string or null`

      The UTC day (ISO 8601 date) on which the attestation was due to stop taking effect; absent when it had no end date or was cleared.

    - `status: optional "accepted_risk" or "completed" or "control_failed" or "unspecified" or null`

      The attested status; absent when the attestation was cleared.

      - `"accepted_risk"`

        An administrator attested that the organization accepts the risk of not meeting the control.

      - `"completed"`

        An administrator attested that the organization meets the control.

      - `"control_failed"`

        An administrator attested that the organization does not meet the control.

      - `"unspecified"`

        Not used. No activity is recorded with this value.

  - `OrgSyncDeletingSynchronizedFilesStarted object`

    Organization started deleting synchronized files.

    - `type: optional "org_sync_deleting_synchronized_files_started"`

      default: org_sync_deleting_synchronized_files_started

    - `actor: APIActor or UserActor or UnauthenticatedUserActor or 9 more`

      - `APIActor object`

        - `type: optional "api_actor"`

          default: api_actor

        - `api_key_id: string`

        - `ip_address: string`

        - `user_agent: string`

      - `UserActor object`

        - `type: optional "user_actor"`

          default: user_actor

        - `email_address: string`

          format: email

        - `ip_address: string`

        - `user_agent: string`

        - `user_id: string`

      - `UnauthenticatedUserActor object`

        - `type: optional "unauthenticated_user_actor"`

          default: unauthenticated_user_actor

        - `ip_address: string`

        - `user_agent: string`

        - `unauthenticated_email_address: optional string or null`

          format: email

      - `AnthropicActor object`

        - `type: optional "anthropic_actor"`

          default: anthropic_actor

        - `email_address: optional string or null`

          format: email

      - `SystemActor object`

        Automated background processing performed by Anthropic systems, acting
        without a user or customer credential.

        - `type: optional "system_actor"`

          default: system_actor

        - `service: optional string or null`

          Name of the automated process that performed the action, when known.

      - `AgentActor object`

        An agent acting under its own identity rather than a user's.

        - `type: optional "agent_actor"`

          default: agent_actor

        - `agent_id: string`

          The agent's ID, such as "cagt_01HX...".

      - `AdminAPIKeyActor object`

        - `type: optional "admin_api_key_actor"`

          default: admin_api_key_actor

        - `admin_api_key_id: string`

        - `ip_address: string`

        - `user_agent: string`

      - `ServiceAccountActor object`

        - `type: optional "service_account_actor"`

          default: service_account_actor

        - `ip_address: string`

        - `service_account_id: string`

        - `user_agent: string`

      - `ScimDirectorySyncActor object`

        - `type: optional "scim_directory_sync_actor"`

          default: scim_directory_sync_actor

        - `directory_id: string`

        - `workos_event_id: string`

        - `idp_connection_type: optional string or null`

      - `FederatedIdentityActor object`

        A federated external workload authenticated via a verified OIDC token.

        Carries the verified issuer, subject, and audience claims from the
        presented JWT.

        - `type: optional "federated_identity_actor"`

          default: federated_identity_actor

        - `issuer: string`

        - `subject: string`

        - `audience: optional array of string`

        - `ip_address: optional string or null`

        - `user_agent: optional string or null`

      - `FederatedActor object`

        An external identity asserted by a trusted provider — a cloud-provider
        gateway or a customer-registered federation issuer — acting without an
        Anthropic-provisioned account or service account.

        - `type: optional "federated_actor"`

          default: federated_actor

        - `provider: Aws or Azure or Gcp or Oidc`

          - `Aws object`

            Asserting party: the AWS account the organization is bound to.

            - `type: optional "aws"`

              default: aws

            - `account_id: string`

            - `signed_principal: string`

              The AWS-signed ARN of the IAM principal that requested the token.

          - `Azure object`

            Asserting party: the Azure subscription the organization is bound to.

            - `type: optional "azure"`

              default: azure

            - `subscription_id: string`

          - `Gcp object`

            Asserting party: the GCP project the organization is bound to.

            - `type: optional "gcp"`

              default: gcp

            - `project_number: string`

          - `Oidc object`

            Asserting party: a customer-registered OIDC federation issuer.

            - `type: optional "oidc"`

              default: oidc

            - `issuer: optional string or null`

              The federation issuer's URL. Null when the presented credential failed verification.

        - `ip_address: optional string or null`

        - `subject: optional string or null`

          The provider's verified identifier for the caller; its form depends on the provider.

        - `user_agent: optional string or null`

      - `AttestedDeviceActor object`

        An attested mobile device authenticated via Apple App Attest.

        - `type: optional "attested_device_actor"`

          default: attested_device_actor

        - `external_client_id: string`

        - `kid_hash: string`

        - `ip_address: optional string or null`

        - `user_agent: optional string or null`

    - `id: optional string`

      Unique identifier for the activity e.g. 'activity_abcd1234'

    - `created_at: optional string`

      When this activity occurred.

      format: date-time

    - `organization_id: optional string or null`

      Organization ID this activity is associated with

    - `organization_uuid: optional string or null`

      Organization UUID where the activity occurred. Null when the activity is not tied to an organization (for example, login and logout events or calls to the Compliance API).

  - `OrgSyncSynchronizedFilesDeleted object`

    Organization synchronized files were deleted.

    - `type: optional "org_sync_synchronized_files_deleted"`

      default: org_sync_synchronized_files_deleted

    - `actor: APIActor or UserActor or UnauthenticatedUserActor or 9 more`

      - `APIActor object`

        - `type: optional "api_actor"`

          default: api_actor

        - `api_key_id: string`

        - `ip_address: string`

        - `user_agent: string`

      - `UserActor object`

        - `type: optional "user_actor"`

          default: user_actor

        - `email_address: string`

          format: email

        - `ip_address: string`

        - `user_agent: string`

        - `user_id: string`

      - `UnauthenticatedUserActor object`

        - `type: optional "unauthenticated_user_actor"`

          default: unauthenticated_user_actor

        - `ip_address: string`

        - `user_agent: string`

        - `unauthenticated_email_address: optional string or null`

          format: email

      - `AnthropicActor object`

        - `type: optional "anthropic_actor"`

          default: anthropic_actor

        - `email_address: optional string or null`

          format: email

      - `SystemActor object`

        Automated background processing performed by Anthropic systems, acting
        without a user or customer credential.

        - `type: optional "system_actor"`

          default: system_actor

        - `service: optional string or null`

          Name of the automated process that performed the action, when known.

      - `AgentActor object`

        An agent acting under its own identity rather than a user's.

        - `type: optional "agent_actor"`

          default: agent_actor

        - `agent_id: string`

          The agent's ID, such as "cagt_01HX...".

      - `AdminAPIKeyActor object`

        - `type: optional "admin_api_key_actor"`

          default: admin_api_key_actor

        - `admin_api_key_id: string`

        - `ip_address: string`

        - `user_agent: string`

      - `ServiceAccountActor object`

        - `type: optional "service_account_actor"`

          default: service_account_actor

        - `ip_address: string`

        - `service_account_id: string`

        - `user_agent: string`

      - `ScimDirectorySyncActor object`

        - `type: optional "scim_directory_sync_actor"`

          default: scim_directory_sync_actor

        - `directory_id: string`

        - `workos_event_id: string`

        - `idp_connection_type: optional string or null`

      - `FederatedIdentityActor object`

        A federated external workload authenticated via a verified OIDC token.

        Carries the verified issuer, subject, and audience claims from the
        presented JWT.

        - `type: optional "federated_identity_actor"`

          default: federated_identity_actor

        - `issuer: string`

        - `subject: string`

        - `audience: optional array of string`

        - `ip_address: optional string or null`

        - `user_agent: optional string or null`

      - `FederatedActor object`

        An external identity asserted by a trusted provider — a cloud-provider
        gateway or a customer-registered federation issuer — acting without an
        Anthropic-provisioned account or service account.

        - `type: optional "federated_actor"`

          default: federated_actor

        - `provider: Aws or Azure or Gcp or Oidc`

          - `Aws object`

            Asserting party: the AWS account the organization is bound to.

            - `type: optional "aws"`

              default: aws

            - `account_id: string`

            - `signed_principal: string`

              The AWS-signed ARN of the IAM principal that requested the token.

          - `Azure object`

            Asserting party: the Azure subscription the organization is bound to.

            - `type: optional "azure"`

              default: azure

            - `subscription_id: string`

          - `Gcp object`

            Asserting party: the GCP project the organization is bound to.

            - `type: optional "gcp"`

              default: gcp

            - `project_number: string`

          - `Oidc object`

            Asserting party: a customer-registered OIDC federation issuer.

            - `type: optional "oidc"`

              default: oidc

            - `issuer: optional string or null`

              The federation issuer's URL. Null when the presented credential failed verification.

        - `ip_address: optional string or null`

        - `subject: optional string or null`

          The provider's verified identifier for the caller; its form depends on the provider.

        - `user_agent: optional string or null`

      - `AttestedDeviceActor object`

        An attested mobile device authenticated via Apple App Attest.

        - `type: optional "attested_device_actor"`

          default: attested_device_actor

        - `external_client_id: string`

        - `kid_hash: string`

        - `ip_address: optional string or null`

        - `user_agent: optional string or null`

    - `id: optional string`

      Unique identifier for the activity e.g. 'activity_abcd1234'

    - `created_at: optional string`

      When this activity occurred.

      format: date-time

    - `organization_id: optional string or null`

      Organization ID this activity is associated with

    - `organization_uuid: optional string or null`

      Organization UUID where the activity occurred. Null when the activity is not tied to an organization (for example, login and logout events or calls to the Compliance API).

  - `OrgTaintAdded object`

    A compliance marker (taint) was added to an organization, for example the marker that records its HIPAA configuration.

    - `type: optional "org_taint_added"`

      default: org_taint_added

    - `actor: APIActor or UserActor or UnauthenticatedUserActor or 9 more`

      - `APIActor object`

        - `type: optional "api_actor"`

          default: api_actor

        - `api_key_id: string`

        - `ip_address: string`

        - `user_agent: string`

      - `UserActor object`

        - `type: optional "user_actor"`

          default: user_actor

        - `email_address: string`

          format: email

        - `ip_address: string`

        - `user_agent: string`

        - `user_id: string`

      - `UnauthenticatedUserActor object`

        - `type: optional "unauthenticated_user_actor"`

          default: unauthenticated_user_actor

        - `ip_address: string`

        - `user_agent: string`

        - `unauthenticated_email_address: optional string or null`

          format: email

      - `AnthropicActor object`

        - `type: optional "anthropic_actor"`

          default: anthropic_actor

        - `email_address: optional string or null`

          format: email

      - `SystemActor object`

        Automated background processing performed by Anthropic systems, acting
        without a user or customer credential.

        - `type: optional "system_actor"`

          default: system_actor

        - `service: optional string or null`

          Name of the automated process that performed the action, when known.

      - `AgentActor object`

        An agent acting under its own identity rather than a user's.

        - `type: optional "agent_actor"`

          default: agent_actor

        - `agent_id: string`

          The agent's ID, such as "cagt_01HX...".

      - `AdminAPIKeyActor object`

        - `type: optional "admin_api_key_actor"`

          default: admin_api_key_actor

        - `admin_api_key_id: string`

        - `ip_address: string`

        - `user_agent: string`

      - `ServiceAccountActor object`

        - `type: optional "service_account_actor"`

          default: service_account_actor

        - `ip_address: string`

        - `service_account_id: string`

        - `user_agent: string`

      - `ScimDirectorySyncActor object`

        - `type: optional "scim_directory_sync_actor"`

          default: scim_directory_sync_actor

        - `directory_id: string`

        - `workos_event_id: string`

        - `idp_connection_type: optional string or null`

      - `FederatedIdentityActor object`

        A federated external workload authenticated via a verified OIDC token.

        Carries the verified issuer, subject, and audience claims from the
        presented JWT.

        - `type: optional "federated_identity_actor"`

          default: federated_identity_actor

        - `issuer: string`

        - `subject: string`

        - `audience: optional array of string`

        - `ip_address: optional string or null`

        - `user_agent: optional string or null`

      - `FederatedActor object`

        An external identity asserted by a trusted provider — a cloud-provider
        gateway or a customer-registered federation issuer — acting without an
        Anthropic-provisioned account or service account.

        - `type: optional "federated_actor"`

          default: federated_actor

        - `provider: Aws or Azure or Gcp or Oidc`

          - `Aws object`

            Asserting party: the AWS account the organization is bound to.

            - `type: optional "aws"`

              default: aws

            - `account_id: string`

            - `signed_principal: string`

              The AWS-signed ARN of the IAM principal that requested the token.

          - `Azure object`

            Asserting party: the Azure subscription the organization is bound to.

            - `type: optional "azure"`

              default: azure

            - `subscription_id: string`

          - `Gcp object`

            Asserting party: the GCP project the organization is bound to.

            - `type: optional "gcp"`

              default: gcp

            - `project_number: string`

          - `Oidc object`

            Asserting party: a customer-registered OIDC federation issuer.

            - `type: optional "oidc"`

              default: oidc

            - `issuer: optional string or null`

              The federation issuer's URL. Null when the presented credential failed verification.

        - `ip_address: optional string or null`

        - `subject: optional string or null`

          The provider's verified identifier for the caller; its form depends on the provider.

        - `user_agent: optional string or null`

      - `AttestedDeviceActor object`

        An attested mobile device authenticated via Apple App Attest.

        - `type: optional "attested_device_actor"`

          default: attested_device_actor

        - `external_client_id: string`

        - `kid_hash: string`

        - `ip_address: optional string or null`

        - `user_agent: optional string or null`

    - `id: optional string`

      Unique identifier for the activity e.g. 'activity_abcd1234'

    - `created_at: optional string`

      When this activity occurred.

      format: date-time

    - `organization_id: optional string or null`

      Organization ID this activity is associated with

    - `organization_uuid: optional string or null`

      Organization UUID where the activity occurred. Null when the activity is not tied to an organization (for example, login and logout events or calls to the Compliance API).

    - `taint: optional string or null`

      The marker that was added, for example the HIPAA marker.

    - `workspace_id: optional string or null`

      Tagged ID of the workspace the marker was applied to. Unset when applied at organization scope.

  - `OrgTaintRemoved object`

    A compliance marker (taint) was removed from an organization.

    - `type: optional "org_taint_removed"`

      default: org_taint_removed

    - `actor: APIActor or UserActor or UnauthenticatedUserActor or 9 more`

      - `APIActor object`

        - `type: optional "api_actor"`

          default: api_actor

        - `api_key_id: string`

        - `ip_address: string`

        - `user_agent: string`

      - `UserActor object`

        - `type: optional "user_actor"`

          default: user_actor

        - `email_address: string`

          format: email

        - `ip_address: string`

        - `user_agent: string`

        - `user_id: string`

      - `UnauthenticatedUserActor object`

        - `type: optional "unauthenticated_user_actor"`

          default: unauthenticated_user_actor

        - `ip_address: string`

        - `user_agent: string`

        - `unauthenticated_email_address: optional string or null`

          format: email

      - `AnthropicActor object`

        - `type: optional "anthropic_actor"`

          default: anthropic_actor

        - `email_address: optional string or null`

          format: email

      - `SystemActor object`

        Automated background processing performed by Anthropic systems, acting
        without a user or customer credential.

        - `type: optional "system_actor"`

          default: system_actor

        - `service: optional string or null`

          Name of the automated process that performed the action, when known.

      - `AgentActor object`

        An agent acting under its own identity rather than a user's.

        - `type: optional "agent_actor"`

          default: agent_actor

        - `agent_id: string`

          The agent's ID, such as "cagt_01HX...".

      - `AdminAPIKeyActor object`

        - `type: optional "admin_api_key_actor"`

          default: admin_api_key_actor

        - `admin_api_key_id: string`

        - `ip_address: string`

        - `user_agent: string`

      - `ServiceAccountActor object`

        - `type: optional "service_account_actor"`

          default: service_account_actor

        - `ip_address: string`

        - `service_account_id: string`

        - `user_agent: string`

      - `ScimDirectorySyncActor object`

        - `type: optional "scim_directory_sync_actor"`

          default: scim_directory_sync_actor

        - `directory_id: string`

        - `workos_event_id: string`

        - `idp_connection_type: optional string or null`

      - `FederatedIdentityActor object`

        A federated external workload authenticated via a verified OIDC token.

        Carries the verified issuer, subject, and audience claims from the
        presented JWT.

        - `type: optional "federated_identity_actor"`

          default: federated_identity_actor

        - `issuer: string`

        - `subject: string`

        - `audience: optional array of string`

        - `ip_address: optional string or null`

        - `user_agent: optional string or null`

      - `FederatedActor object`

        An external identity asserted by a trusted provider — a cloud-provider
        gateway or a customer-registered federation issuer — acting without an
        Anthropic-provisioned account or service account.

        - `type: optional "federated_actor"`

          default: federated_actor

        - `provider: Aws or Azure or Gcp or Oidc`

          - `Aws object`

            Asserting party: the AWS account the organization is bound to.

            - `type: optional "aws"`

              default: aws

            - `account_id: string`

            - `signed_principal: string`

              The AWS-signed ARN of the IAM principal that requested the token.

          - `Azure object`

            Asserting party: the Azure subscription the organization is bound to.

            - `type: optional "azure"`

              default: azure

            - `subscription_id: string`

          - `Gcp object`

            Asserting party: the GCP project the organization is bound to.

            - `type: optional "gcp"`

              default: gcp

            - `project_number: string`

          - `Oidc object`

            Asserting party: a customer-registered OIDC federation issuer.

            - `type: optional "oidc"`

              default: oidc

            - `issuer: optional string or null`

              The federation issuer's URL. Null when the presented credential failed verification.

        - `ip_address: optional string or null`

        - `subject: optional string or null`

          The provider's verified identifier for the caller; its form depends on the provider.

        - `user_agent: optional string or null`

      - `AttestedDeviceActor object`

        An attested mobile device authenticated via Apple App Attest.

        - `type: optional "attested_device_actor"`

          default: attested_device_actor

        - `external_client_id: string`

        - `kid_hash: string`

        - `ip_address: optional string or null`

        - `user_agent: optional string or null`

    - `id: optional string`

      Unique identifier for the activity e.g. 'activity_abcd1234'

    - `created_at: optional string`

      When this activity occurred.

      format: date-time

    - `organization_id: optional string or null`

      Organization ID this activity is associated with

    - `organization_uuid: optional string or null`

      Organization UUID where the activity occurred. Null when the activity is not tied to an organization (for example, login and logout events or calls to the Compliance API).

    - `taint: optional string or null`

      The marker that was removed, for example the HIPAA marker.

  - `OrgUserDeleted object`

    User was removed from organization.

    - `type: optional "org_user_deleted"`

      default: org_user_deleted

    - `actor: APIActor or UserActor or UnauthenticatedUserActor or 9 more`

      - `APIActor object`

        - `type: optional "api_actor"`

          default: api_actor

        - `api_key_id: string`

        - `ip_address: string`

        - `user_agent: string`

      - `UserActor object`

        - `type: optional "user_actor"`

          default: user_actor

        - `email_address: string`

          format: email

        - `ip_address: string`

        - `user_agent: string`

        - `user_id: string`

      - `UnauthenticatedUserActor object`

        - `type: optional "unauthenticated_user_actor"`

          default: unauthenticated_user_actor

        - `ip_address: string`

        - `user_agent: string`

        - `unauthenticated_email_address: optional string or null`

          format: email

      - `AnthropicActor object`

        - `type: optional "anthropic_actor"`

          default: anthropic_actor

        - `email_address: optional string or null`

          format: email

      - `SystemActor object`

        Automated background processing performed by Anthropic systems, acting
        without a user or customer credential.

        - `type: optional "system_actor"`

          default: system_actor

        - `service: optional string or null`

          Name of the automated process that performed the action, when known.

      - `AgentActor object`

        An agent acting under its own identity rather than a user's.

        - `type: optional "agent_actor"`

          default: agent_actor

        - `agent_id: string`

          The agent's ID, such as "cagt_01HX...".

      - `AdminAPIKeyActor object`

        - `type: optional "admin_api_key_actor"`

          default: admin_api_key_actor

        - `admin_api_key_id: string`

        - `ip_address: string`

        - `user_agent: string`

      - `ServiceAccountActor object`

        - `type: optional "service_account_actor"`

          default: service_account_actor

        - `ip_address: string`

        - `service_account_id: string`

        - `user_agent: string`

      - `ScimDirectorySyncActor object`

        - `type: optional "scim_directory_sync_actor"`

          default: scim_directory_sync_actor

        - `directory_id: string`

        - `workos_event_id: string`

        - `idp_connection_type: optional string or null`

      - `FederatedIdentityActor object`

        A federated external workload authenticated via a verified OIDC token.

        Carries the verified issuer, subject, and audience claims from the
        presented JWT.

        - `type: optional "federated_identity_actor"`

          default: federated_identity_actor

        - `issuer: string`

        - `subject: string`

        - `audience: optional array of string`

        - `ip_address: optional string or null`

        - `user_agent: optional string or null`

      - `FederatedActor object`

        An external identity asserted by a trusted provider — a cloud-provider
        gateway or a customer-registered federation issuer — acting without an
        Anthropic-provisioned account or service account.

        - `type: optional "federated_actor"`

          default: federated_actor

        - `provider: Aws or Azure or Gcp or Oidc`

          - `Aws object`

            Asserting party: the AWS account the organization is bound to.

            - `type: optional "aws"`

              default: aws

            - `account_id: string`

            - `signed_principal: string`

              The AWS-signed ARN of the IAM principal that requested the token.

          - `Azure object`

            Asserting party: the Azure subscription the organization is bound to.

            - `type: optional "azure"`

              default: azure

            - `subscription_id: string`

          - `Gcp object`

            Asserting party: the GCP project the organization is bound to.

            - `type: optional "gcp"`

              default: gcp

            - `project_number: string`

          - `Oidc object`

            Asserting party: a customer-registered OIDC federation issuer.

            - `type: optional "oidc"`

              default: oidc

            - `issuer: optional string or null`

              The federation issuer's URL. Null when the presented credential failed verification.

        - `ip_address: optional string or null`

        - `subject: optional string or null`

          The provider's verified identifier for the caller; its form depends on the provider.

        - `user_agent: optional string or null`

      - `AttestedDeviceActor object`

        An attested mobile device authenticated via Apple App Attest.

        - `type: optional "attested_device_actor"`

          default: attested_device_actor

        - `external_client_id: string`

        - `kid_hash: string`

        - `ip_address: optional string or null`

        - `user_agent: optional string or null`

    - `id: optional string`

      Unique identifier for the activity e.g. 'activity_abcd1234'

    - `created_at: optional string`

      When this activity occurred.

      format: date-time

    - `deleted_user_email: optional string or null`

      Email address of the member who was removed, when known.

    - `deleted_user_id: optional string or null`

      Tagged ID of the member who was removed from the organization, e.g. "user_01HX...".

    - `organization_id: optional string or null`

      Organization ID this activity is associated with

    - `organization_uuid: optional string or null`

      Organization UUID where the activity occurred. Null when the activity is not tied to an organization (for example, login and logout events or calls to the Compliance API).

  - `OrgUserInviteAccepted object`

    Organization user invite was accepted.

    - `type: optional "org_user_invite_accepted"`

      default: org_user_invite_accepted

    - `actor: APIActor or UserActor or UnauthenticatedUserActor or 9 more`

      - `APIActor object`

        - `type: optional "api_actor"`

          default: api_actor

        - `api_key_id: string`

        - `ip_address: string`

        - `user_agent: string`

      - `UserActor object`

        - `type: optional "user_actor"`

          default: user_actor

        - `email_address: string`

          format: email

        - `ip_address: string`

        - `user_agent: string`

        - `user_id: string`

      - `UnauthenticatedUserActor object`

        - `type: optional "unauthenticated_user_actor"`

          default: unauthenticated_user_actor

        - `ip_address: string`

        - `user_agent: string`

        - `unauthenticated_email_address: optional string or null`

          format: email

      - `AnthropicActor object`

        - `type: optional "anthropic_actor"`

          default: anthropic_actor

        - `email_address: optional string or null`

          format: email

      - `SystemActor object`

        Automated background processing performed by Anthropic systems, acting
        without a user or customer credential.

        - `type: optional "system_actor"`

          default: system_actor

        - `service: optional string or null`

          Name of the automated process that performed the action, when known.

      - `AgentActor object`

        An agent acting under its own identity rather than a user's.

        - `type: optional "agent_actor"`

          default: agent_actor

        - `agent_id: string`

          The agent's ID, such as "cagt_01HX...".

      - `AdminAPIKeyActor object`

        - `type: optional "admin_api_key_actor"`

          default: admin_api_key_actor

        - `admin_api_key_id: string`

        - `ip_address: string`

        - `user_agent: string`

      - `ServiceAccountActor object`

        - `type: optional "service_account_actor"`

          default: service_account_actor

        - `ip_address: string`

        - `service_account_id: string`

        - `user_agent: string`

      - `ScimDirectorySyncActor object`

        - `type: optional "scim_directory_sync_actor"`

          default: scim_directory_sync_actor

        - `directory_id: string`

        - `workos_event_id: string`

        - `idp_connection_type: optional string or null`

      - `FederatedIdentityActor object`

        A federated external workload authenticated via a verified OIDC token.

        Carries the verified issuer, subject, and audience claims from the
        presented JWT.

        - `type: optional "federated_identity_actor"`

          default: federated_identity_actor

        - `issuer: string`

        - `subject: string`

        - `audience: optional array of string`

        - `ip_address: optional string or null`

        - `user_agent: optional string or null`

      - `FederatedActor object`

        An external identity asserted by a trusted provider — a cloud-provider
        gateway or a customer-registered federation issuer — acting without an
        Anthropic-provisioned account or service account.

        - `type: optional "federated_actor"`

          default: federated_actor

        - `provider: Aws or Azure or Gcp or Oidc`

          - `Aws object`

            Asserting party: the AWS account the organization is bound to.

            - `type: optional "aws"`

              default: aws

            - `account_id: string`

            - `signed_principal: string`

              The AWS-signed ARN of the IAM principal that requested the token.

          - `Azure object`

            Asserting party: the Azure subscription the organization is bound to.

            - `type: optional "azure"`

              default: azure

            - `subscription_id: string`

          - `Gcp object`

            Asserting party: the GCP project the organization is bound to.

            - `type: optional "gcp"`

              default: gcp

            - `project_number: string`

          - `Oidc object`

            Asserting party: a customer-registered OIDC federation issuer.

            - `type: optional "oidc"`

              default: oidc

            - `issuer: optional string or null`

              The federation issuer's URL. Null when the presented credential failed verification.

        - `ip_address: optional string or null`

        - `subject: optional string or null`

          The provider's verified identifier for the caller; its form depends on the provider.

        - `user_agent: optional string or null`

      - `AttestedDeviceActor object`

        An attested mobile device authenticated via Apple App Attest.

        - `type: optional "attested_device_actor"`

          default: attested_device_actor

        - `external_client_id: string`

        - `kid_hash: string`

        - `ip_address: optional string or null`

        - `user_agent: optional string or null`

    - `id: optional string`

      Unique identifier for the activity e.g. 'activity_abcd1234'

    - `created_at: optional string`

      When this activity occurred.

      format: date-time

    - `invite_id: optional string or null`

      Tagged ID of the invite that was accepted.

    - `organization_id: optional string or null`

      Organization ID this activity is associated with

    - `organization_uuid: optional string or null`

      Organization UUID where the activity occurred. Null when the activity is not tied to an organization (for example, login and logout events or calls to the Compliance API).

    - `rbac_group_ids: optional array of string or null`

      RBAC group IDs the user was added to on acceptance, as confirmed by the group service (absent on rows written before this was recorded, and when the invite carried no groups)

  - `OrgUserInviteDeleted object`

    Organization user invite was deleted.

    - `type: optional "org_user_invite_deleted"`

      default: org_user_invite_deleted

    - `actor: APIActor or UserActor or UnauthenticatedUserActor or 9 more`

      - `APIActor object`

        - `type: optional "api_actor"`

          default: api_actor

        - `api_key_id: string`

        - `ip_address: string`

        - `user_agent: string`

      - `UserActor object`

        - `type: optional "user_actor"`

          default: user_actor

        - `email_address: string`

          format: email

        - `ip_address: string`

        - `user_agent: string`

        - `user_id: string`

      - `UnauthenticatedUserActor object`

        - `type: optional "unauthenticated_user_actor"`

          default: unauthenticated_user_actor

        - `ip_address: string`

        - `user_agent: string`

        - `unauthenticated_email_address: optional string or null`

          format: email

      - `AnthropicActor object`

        - `type: optional "anthropic_actor"`

          default: anthropic_actor

        - `email_address: optional string or null`

          format: email

      - `SystemActor object`

        Automated background processing performed by Anthropic systems, acting
        without a user or customer credential.

        - `type: optional "system_actor"`

          default: system_actor

        - `service: optional string or null`

          Name of the automated process that performed the action, when known.

      - `AgentActor object`

        An agent acting under its own identity rather than a user's.

        - `type: optional "agent_actor"`

          default: agent_actor

        - `agent_id: string`

          The agent's ID, such as "cagt_01HX...".

      - `AdminAPIKeyActor object`

        - `type: optional "admin_api_key_actor"`

          default: admin_api_key_actor

        - `admin_api_key_id: string`

        - `ip_address: string`

        - `user_agent: string`

      - `ServiceAccountActor object`

        - `type: optional "service_account_actor"`

          default: service_account_actor

        - `ip_address: string`

        - `service_account_id: string`

        - `user_agent: string`

      - `ScimDirectorySyncActor object`

        - `type: optional "scim_directory_sync_actor"`

          default: scim_directory_sync_actor

        - `directory_id: string`

        - `workos_event_id: string`

        - `idp_connection_type: optional string or null`

      - `FederatedIdentityActor object`

        A federated external workload authenticated via a verified OIDC token.

        Carries the verified issuer, subject, and audience claims from the
        presented JWT.

        - `type: optional "federated_identity_actor"`

          default: federated_identity_actor

        - `issuer: string`

        - `subject: string`

        - `audience: optional array of string`

        - `ip_address: optional string or null`

        - `user_agent: optional string or null`

      - `FederatedActor object`

        An external identity asserted by a trusted provider — a cloud-provider
        gateway or a customer-registered federation issuer — acting without an
        Anthropic-provisioned account or service account.

        - `type: optional "federated_actor"`

          default: federated_actor

        - `provider: Aws or Azure or Gcp or Oidc`

          - `Aws object`

            Asserting party: the AWS account the organization is bound to.

            - `type: optional "aws"`

              default: aws

            - `account_id: string`

            - `signed_principal: string`

              The AWS-signed ARN of the IAM principal that requested the token.

          - `Azure object`

            Asserting party: the Azure subscription the organization is bound to.

            - `type: optional "azure"`

              default: azure

            - `subscription_id: string`

          - `Gcp object`

            Asserting party: the GCP project the organization is bound to.

            - `type: optional "gcp"`

              default: gcp

            - `project_number: string`

          - `Oidc object`

            Asserting party: a customer-registered OIDC federation issuer.

            - `type: optional "oidc"`

              default: oidc

            - `issuer: optional string or null`

              The federation issuer's URL. Null when the presented credential failed verification.

        - `ip_address: optional string or null`

        - `subject: optional string or null`

          The provider's verified identifier for the caller; its form depends on the provider.

        - `user_agent: optional string or null`

      - `AttestedDeviceActor object`

        An attested mobile device authenticated via Apple App Attest.

        - `type: optional "attested_device_actor"`

          default: attested_device_actor

        - `external_client_id: string`

        - `kid_hash: string`

        - `ip_address: optional string or null`

        - `user_agent: optional string or null`

    - `id: optional string`

      Unique identifier for the activity e.g. 'activity_abcd1234'

    - `created_at: optional string`

      When this activity occurred.

      format: date-time

    - `invite_id: optional string or null`

      Tagged ID of the invite that was deleted.

    - `organization_id: optional string or null`

      Organization ID this activity is associated with

    - `organization_uuid: optional string or null`

      Organization UUID where the activity occurred. Null when the activity is not tied to an organization (for example, login and logout events or calls to the Compliance API).

  - `OrgUserInviteReSent object`

    Organization user invite was re-sent.

    - `type: optional "org_user_invite_re_sent"`

      default: org_user_invite_re_sent

    - `actor: APIActor or UserActor or UnauthenticatedUserActor or 9 more`

      - `APIActor object`

        - `type: optional "api_actor"`

          default: api_actor

        - `api_key_id: string`

        - `ip_address: string`

        - `user_agent: string`

      - `UserActor object`

        - `type: optional "user_actor"`

          default: user_actor

        - `email_address: string`

          format: email

        - `ip_address: string`

        - `user_agent: string`

        - `user_id: string`

      - `UnauthenticatedUserActor object`

        - `type: optional "unauthenticated_user_actor"`

          default: unauthenticated_user_actor

        - `ip_address: string`

        - `user_agent: string`

        - `unauthenticated_email_address: optional string or null`

          format: email

      - `AnthropicActor object`

        - `type: optional "anthropic_actor"`

          default: anthropic_actor

        - `email_address: optional string or null`

          format: email

      - `SystemActor object`

        Automated background processing performed by Anthropic systems, acting
        without a user or customer credential.

        - `type: optional "system_actor"`

          default: system_actor

        - `service: optional string or null`

          Name of the automated process that performed the action, when known.

      - `AgentActor object`

        An agent acting under its own identity rather than a user's.

        - `type: optional "agent_actor"`

          default: agent_actor

        - `agent_id: string`

          The agent's ID, such as "cagt_01HX...".

      - `AdminAPIKeyActor object`

        - `type: optional "admin_api_key_actor"`

          default: admin_api_key_actor

        - `admin_api_key_id: string`

        - `ip_address: string`

        - `user_agent: string`

      - `ServiceAccountActor object`

        - `type: optional "service_account_actor"`

          default: service_account_actor

        - `ip_address: string`

        - `service_account_id: string`

        - `user_agent: string`

      - `ScimDirectorySyncActor object`

        - `type: optional "scim_directory_sync_actor"`

          default: scim_directory_sync_actor

        - `directory_id: string`

        - `workos_event_id: string`

        - `idp_connection_type: optional string or null`

      - `FederatedIdentityActor object`

        A federated external workload authenticated via a verified OIDC token.

        Carries the verified issuer, subject, and audience claims from the
        presented JWT.

        - `type: optional "federated_identity_actor"`

          default: federated_identity_actor

        - `issuer: string`

        - `subject: string`

        - `audience: optional array of string`

        - `ip_address: optional string or null`

        - `user_agent: optional string or null`

      - `FederatedActor object`

        An external identity asserted by a trusted provider — a cloud-provider
        gateway or a customer-registered federation issuer — acting without an
        Anthropic-provisioned account or service account.

        - `type: optional "federated_actor"`

          default: federated_actor

        - `provider: Aws or Azure or Gcp or Oidc`

          - `Aws object`

            Asserting party: the AWS account the organization is bound to.

            - `type: optional "aws"`

              default: aws

            - `account_id: string`

            - `signed_principal: string`

              The AWS-signed ARN of the IAM principal that requested the token.

          - `Azure object`

            Asserting party: the Azure subscription the organization is bound to.

            - `type: optional "azure"`

              default: azure

            - `subscription_id: string`

          - `Gcp object`

            Asserting party: the GCP project the organization is bound to.

            - `type: optional "gcp"`

              default: gcp

            - `project_number: string`

          - `Oidc object`

            Asserting party: a customer-registered OIDC federation issuer.

            - `type: optional "oidc"`

              default: oidc

            - `issuer: optional string or null`

              The federation issuer's URL. Null when the presented credential failed verification.

        - `ip_address: optional string or null`

        - `subject: optional string or null`

          The provider's verified identifier for the caller; its form depends on the provider.

        - `user_agent: optional string or null`

      - `AttestedDeviceActor object`

        An attested mobile device authenticated via Apple App Attest.

        - `type: optional "attested_device_actor"`

          default: attested_device_actor

        - `external_client_id: string`

        - `kid_hash: string`

        - `ip_address: optional string or null`

        - `user_agent: optional string or null`

    - `id: optional string`

      Unique identifier for the activity e.g. 'activity_abcd1234'

    - `created_at: optional string`

      When this activity occurred.

      format: date-time

    - `invited_email: optional string or null`

      Email address the invite was re-sent to.

    - `invited_role: optional string or null`

      Role the invited user will receive on joining

    - `invited_seat_tier: optional string or null`

      Seat tier the invited user will receive on joining

    - `organization_id: optional string or null`

      Organization ID this activity is associated with

    - `organization_uuid: optional string or null`

      Organization UUID where the activity occurred. Null when the activity is not tied to an organization (for example, login and logout events or calls to the Compliance API).

  - `OrgUserInviteRejected object`

    Organization user invite was rejected.

    - `type: optional "org_user_invite_rejected"`

      default: org_user_invite_rejected

    - `actor: APIActor or UserActor or UnauthenticatedUserActor or 9 more`

      - `APIActor object`

        - `type: optional "api_actor"`

          default: api_actor

        - `api_key_id: string`

        - `ip_address: string`

        - `user_agent: string`

      - `UserActor object`

        - `type: optional "user_actor"`

          default: user_actor

        - `email_address: string`

          format: email

        - `ip_address: string`

        - `user_agent: string`

        - `user_id: string`

      - `UnauthenticatedUserActor object`

        - `type: optional "unauthenticated_user_actor"`

          default: unauthenticated_user_actor

        - `ip_address: string`

        - `user_agent: string`

        - `unauthenticated_email_address: optional string or null`

          format: email

      - `AnthropicActor object`

        - `type: optional "anthropic_actor"`

          default: anthropic_actor

        - `email_address: optional string or null`

          format: email

      - `SystemActor object`

        Automated background processing performed by Anthropic systems, acting
        without a user or customer credential.

        - `type: optional "system_actor"`

          default: system_actor

        - `service: optional string or null`

          Name of the automated process that performed the action, when known.

      - `AgentActor object`

        An agent acting under its own identity rather than a user's.

        - `type: optional "agent_actor"`

          default: agent_actor

        - `agent_id: string`

          The agent's ID, such as "cagt_01HX...".

      - `AdminAPIKeyActor object`

        - `type: optional "admin_api_key_actor"`

          default: admin_api_key_actor

        - `admin_api_key_id: string`

        - `ip_address: string`

        - `user_agent: string`

      - `ServiceAccountActor object`

        - `type: optional "service_account_actor"`

          default: service_account_actor

        - `ip_address: string`

        - `service_account_id: string`

        - `user_agent: string`

      - `ScimDirectorySyncActor object`

        - `type: optional "scim_directory_sync_actor"`

          default: scim_directory_sync_actor

        - `directory_id: string`

        - `workos_event_id: string`

        - `idp_connection_type: optional string or null`

      - `FederatedIdentityActor object`

        A federated external workload authenticated via a verified OIDC token.

        Carries the verified issuer, subject, and audience claims from the
        presented JWT.

        - `type: optional "federated_identity_actor"`

          default: federated_identity_actor

        - `issuer: string`

        - `subject: string`

        - `audience: optional array of string`

        - `ip_address: optional string or null`

        - `user_agent: optional string or null`

      - `FederatedActor object`

        An external identity asserted by a trusted provider — a cloud-provider
        gateway or a customer-registered federation issuer — acting without an
        Anthropic-provisioned account or service account.

        - `type: optional "federated_actor"`

          default: federated_actor

        - `provider: Aws or Azure or Gcp or Oidc`

          - `Aws object`

            Asserting party: the AWS account the organization is bound to.

            - `type: optional "aws"`

              default: aws

            - `account_id: string`

            - `signed_principal: string`

              The AWS-signed ARN of the IAM principal that requested the token.

          - `Azure object`

            Asserting party: the Azure subscription the organization is bound to.

            - `type: optional "azure"`

              default: azure

            - `subscription_id: string`

          - `Gcp object`

            Asserting party: the GCP project the organization is bound to.

            - `type: optional "gcp"`

              default: gcp

            - `project_number: string`

          - `Oidc object`

            Asserting party: a customer-registered OIDC federation issuer.

            - `type: optional "oidc"`

              default: oidc

            - `issuer: optional string or null`

              The federation issuer's URL. Null when the presented credential failed verification.

        - `ip_address: optional string or null`

        - `subject: optional string or null`

          The provider's verified identifier for the caller; its form depends on the provider.

        - `user_agent: optional string or null`

      - `AttestedDeviceActor object`

        An attested mobile device authenticated via Apple App Attest.

        - `type: optional "attested_device_actor"`

          default: attested_device_actor

        - `external_client_id: string`

        - `kid_hash: string`

        - `ip_address: optional string or null`

        - `user_agent: optional string or null`

    - `id: optional string`

      Unique identifier for the activity e.g. 'activity_abcd1234'

    - `created_at: optional string`

      When this activity occurred.

      format: date-time

    - `invite_id: optional string or null`

      Tagged ID of the invite that was rejected.

    - `organization_id: optional string or null`

      Organization ID this activity is associated with

    - `organization_uuid: optional string or null`

      Organization UUID where the activity occurred. Null when the activity is not tied to an organization (for example, login and logout events or calls to the Compliance API).

  - `OrgUserInviteSent object`

    Organization user invite was sent.

    - `type: optional "org_user_invite_sent"`

      default: org_user_invite_sent

    - `actor: APIActor or UserActor or UnauthenticatedUserActor or 9 more`

      - `APIActor object`

        - `type: optional "api_actor"`

          default: api_actor

        - `api_key_id: string`

        - `ip_address: string`

        - `user_agent: string`

      - `UserActor object`

        - `type: optional "user_actor"`

          default: user_actor

        - `email_address: string`

          format: email

        - `ip_address: string`

        - `user_agent: string`

        - `user_id: string`

      - `UnauthenticatedUserActor object`

        - `type: optional "unauthenticated_user_actor"`

          default: unauthenticated_user_actor

        - `ip_address: string`

        - `user_agent: string`

        - `unauthenticated_email_address: optional string or null`

          format: email

      - `AnthropicActor object`

        - `type: optional "anthropic_actor"`

          default: anthropic_actor

        - `email_address: optional string or null`

          format: email

      - `SystemActor object`

        Automated background processing performed by Anthropic systems, acting
        without a user or customer credential.

        - `type: optional "system_actor"`

          default: system_actor

        - `service: optional string or null`

          Name of the automated process that performed the action, when known.

      - `AgentActor object`

        An agent acting under its own identity rather than a user's.

        - `type: optional "agent_actor"`

          default: agent_actor

        - `agent_id: string`

          The agent's ID, such as "cagt_01HX...".

      - `AdminAPIKeyActor object`

        - `type: optional "admin_api_key_actor"`

          default: admin_api_key_actor

        - `admin_api_key_id: string`

        - `ip_address: string`

        - `user_agent: string`

      - `ServiceAccountActor object`

        - `type: optional "service_account_actor"`

          default: service_account_actor

        - `ip_address: string`

        - `service_account_id: string`

        - `user_agent: string`

      - `ScimDirectorySyncActor object`

        - `type: optional "scim_directory_sync_actor"`

          default: scim_directory_sync_actor

        - `directory_id: string`

        - `workos_event_id: string`

        - `idp_connection_type: optional string or null`

      - `FederatedIdentityActor object`

        A federated external workload authenticated via a verified OIDC token.

        Carries the verified issuer, subject, and audience claims from the
        presented JWT.

        - `type: optional "federated_identity_actor"`

          default: federated_identity_actor

        - `issuer: string`

        - `subject: string`

        - `audience: optional array of string`

        - `ip_address: optional string or null`

        - `user_agent: optional string or null`

      - `FederatedActor object`

        An external identity asserted by a trusted provider — a cloud-provider
        gateway or a customer-registered federation issuer — acting without an
        Anthropic-provisioned account or service account.

        - `type: optional "federated_actor"`

          default: federated_actor

        - `provider: Aws or Azure or Gcp or Oidc`

          - `Aws object`

            Asserting party: the AWS account the organization is bound to.

            - `type: optional "aws"`

              default: aws

            - `account_id: string`

            - `signed_principal: string`

              The AWS-signed ARN of the IAM principal that requested the token.

          - `Azure object`

            Asserting party: the Azure subscription the organization is bound to.

            - `type: optional "azure"`

              default: azure

            - `subscription_id: string`

          - `Gcp object`

            Asserting party: the GCP project the organization is bound to.

            - `type: optional "gcp"`

              default: gcp

            - `project_number: string`

          - `Oidc object`

            Asserting party: a customer-registered OIDC federation issuer.

            - `type: optional "oidc"`

              default: oidc

            - `issuer: optional string or null`

              The federation issuer's URL. Null when the presented credential failed verification.

        - `ip_address: optional string or null`

        - `subject: optional string or null`

          The provider's verified identifier for the caller; its form depends on the provider.

        - `user_agent: optional string or null`

      - `AttestedDeviceActor object`

        An attested mobile device authenticated via Apple App Attest.

        - `type: optional "attested_device_actor"`

          default: attested_device_actor

        - `external_client_id: string`

        - `kid_hash: string`

        - `ip_address: optional string or null`

        - `user_agent: optional string or null`

    - `id: optional string`

      Unique identifier for the activity e.g. 'activity_abcd1234'

    - `created_at: optional string`

      When this activity occurred.

      format: date-time

    - `invited_email: optional string or null`

      Email address the invite was sent to.

    - `invited_rbac_group_ids: optional array of string or null`

      RBAC group IDs the invited user will be added to on joining

    - `invited_role: optional string or null`

      Role the invited user will receive on joining.

    - `invited_seat_tier: optional string or null`

      Seat tier the invited user will receive on joining

    - `organization_id: optional string or null`

      Organization ID this activity is associated with

    - `organization_uuid: optional string or null`

      Organization UUID where the activity occurred. Null when the activity is not tied to an organization (for example, login and logout events or calls to the Compliance API).

  - `OrgUserLeft object`

    User removed themselves from organization.

    - `type: optional "org_user_left"`

      default: org_user_left

    - `actor: APIActor or UserActor or UnauthenticatedUserActor or 9 more`

      - `APIActor object`

        - `type: optional "api_actor"`

          default: api_actor

        - `api_key_id: string`

        - `ip_address: string`

        - `user_agent: string`

      - `UserActor object`

        - `type: optional "user_actor"`

          default: user_actor

        - `email_address: string`

          format: email

        - `ip_address: string`

        - `user_agent: string`

        - `user_id: string`

      - `UnauthenticatedUserActor object`

        - `type: optional "unauthenticated_user_actor"`

          default: unauthenticated_user_actor

        - `ip_address: string`

        - `user_agent: string`

        - `unauthenticated_email_address: optional string or null`

          format: email

      - `AnthropicActor object`

        - `type: optional "anthropic_actor"`

          default: anthropic_actor

        - `email_address: optional string or null`

          format: email

      - `SystemActor object`

        Automated background processing performed by Anthropic systems, acting
        without a user or customer credential.

        - `type: optional "system_actor"`

          default: system_actor

        - `service: optional string or null`

          Name of the automated process that performed the action, when known.

      - `AgentActor object`

        An agent acting under its own identity rather than a user's.

        - `type: optional "agent_actor"`

          default: agent_actor

        - `agent_id: string`

          The agent's ID, such as "cagt_01HX...".

      - `AdminAPIKeyActor object`

        - `type: optional "admin_api_key_actor"`

          default: admin_api_key_actor

        - `admin_api_key_id: string`

        - `ip_address: string`

        - `user_agent: string`

      - `ServiceAccountActor object`

        - `type: optional "service_account_actor"`

          default: service_account_actor

        - `ip_address: string`

        - `service_account_id: string`

        - `user_agent: string`

      - `ScimDirectorySyncActor object`

        - `type: optional "scim_directory_sync_actor"`

          default: scim_directory_sync_actor

        - `directory_id: string`

        - `workos_event_id: string`

        - `idp_connection_type: optional string or null`

      - `FederatedIdentityActor object`

        A federated external workload authenticated via a verified OIDC token.

        Carries the verified issuer, subject, and audience claims from the
        presented JWT.

        - `type: optional "federated_identity_actor"`

          default: federated_identity_actor

        - `issuer: string`

        - `subject: string`

        - `audience: optional array of string`

        - `ip_address: optional string or null`

        - `user_agent: optional string or null`

      - `FederatedActor object`

        An external identity asserted by a trusted provider — a cloud-provider
        gateway or a customer-registered federation issuer — acting without an
        Anthropic-provisioned account or service account.

        - `type: optional "federated_actor"`

          default: federated_actor

        - `provider: Aws or Azure or Gcp or Oidc`

          - `Aws object`

            Asserting party: the AWS account the organization is bound to.

            - `type: optional "aws"`

              default: aws

            - `account_id: string`

            - `signed_principal: string`

              The AWS-signed ARN of the IAM principal that requested the token.

          - `Azure object`

            Asserting party: the Azure subscription the organization is bound to.

            - `type: optional "azure"`

              default: azure

            - `subscription_id: string`

          - `Gcp object`

            Asserting party: the GCP project the organization is bound to.

            - `type: optional "gcp"`

              default: gcp

            - `project_number: string`

          - `Oidc object`

            Asserting party: a customer-registered OIDC federation issuer.

            - `type: optional "oidc"`

              default: oidc

            - `issuer: optional string or null`

              The federation issuer's URL. Null when the presented credential failed verification.

        - `ip_address: optional string or null`

        - `subject: optional string or null`

          The provider's verified identifier for the caller; its form depends on the provider.

        - `user_agent: optional string or null`

      - `AttestedDeviceActor object`

        An attested mobile device authenticated via Apple App Attest.

        - `type: optional "attested_device_actor"`

          default: attested_device_actor

        - `external_client_id: string`

        - `kid_hash: string`

        - `ip_address: optional string or null`

        - `user_agent: optional string or null`

    - `id: optional string`

      Unique identifier for the activity e.g. 'activity_abcd1234'

    - `created_at: optional string`

      When this activity occurred.

      format: date-time

    - `organization_id: optional string or null`

      Organization ID this activity is associated with

    - `organization_uuid: optional string or null`

      Organization UUID where the activity occurred. Null when the activity is not tied to an organization (for example, login and logout events or calls to the Compliance API).

    - `previous_role: optional string or null`

      The role the member held in the organization before leaving, e.g. "user" or "admin".

  - `OrgUserSharesRetained object`

    A member left or was removed from the organization while projects, skills, plugins, or chats they had shared were still shared, and those shares were kept.

    - `type: optional "org_user_shares_retained"`

      default: org_user_shares_retained

    - `actor: APIActor or UserActor or UnauthenticatedUserActor or 9 more`

      - `APIActor object`

        - `type: optional "api_actor"`

          default: api_actor

        - `api_key_id: string`

        - `ip_address: string`

        - `user_agent: string`

      - `UserActor object`

        - `type: optional "user_actor"`

          default: user_actor

        - `email_address: string`

          format: email

        - `ip_address: string`

        - `user_agent: string`

        - `user_id: string`

      - `UnauthenticatedUserActor object`

        - `type: optional "unauthenticated_user_actor"`

          default: unauthenticated_user_actor

        - `ip_address: string`

        - `user_agent: string`

        - `unauthenticated_email_address: optional string or null`

          format: email

      - `AnthropicActor object`

        - `type: optional "anthropic_actor"`

          default: anthropic_actor

        - `email_address: optional string or null`

          format: email

      - `SystemActor object`

        Automated background processing performed by Anthropic systems, acting
        without a user or customer credential.

        - `type: optional "system_actor"`

          default: system_actor

        - `service: optional string or null`

          Name of the automated process that performed the action, when known.

      - `AgentActor object`

        An agent acting under its own identity rather than a user's.

        - `type: optional "agent_actor"`

          default: agent_actor

        - `agent_id: string`

          The agent's ID, such as "cagt_01HX...".

      - `AdminAPIKeyActor object`

        - `type: optional "admin_api_key_actor"`

          default: admin_api_key_actor

        - `admin_api_key_id: string`

        - `ip_address: string`

        - `user_agent: string`

      - `ServiceAccountActor object`

        - `type: optional "service_account_actor"`

          default: service_account_actor

        - `ip_address: string`

        - `service_account_id: string`

        - `user_agent: string`

      - `ScimDirectorySyncActor object`

        - `type: optional "scim_directory_sync_actor"`

          default: scim_directory_sync_actor

        - `directory_id: string`

        - `workos_event_id: string`

        - `idp_connection_type: optional string or null`

      - `FederatedIdentityActor object`

        A federated external workload authenticated via a verified OIDC token.

        Carries the verified issuer, subject, and audience claims from the
        presented JWT.

        - `type: optional "federated_identity_actor"`

          default: federated_identity_actor

        - `issuer: string`

        - `subject: string`

        - `audience: optional array of string`

        - `ip_address: optional string or null`

        - `user_agent: optional string or null`

      - `FederatedActor object`

        An external identity asserted by a trusted provider — a cloud-provider
        gateway or a customer-registered federation issuer — acting without an
        Anthropic-provisioned account or service account.

        - `type: optional "federated_actor"`

          default: federated_actor

        - `provider: Aws or Azure or Gcp or Oidc`

          - `Aws object`

            Asserting party: the AWS account the organization is bound to.

            - `type: optional "aws"`

              default: aws

            - `account_id: string`

            - `signed_principal: string`

              The AWS-signed ARN of the IAM principal that requested the token.

          - `Azure object`

            Asserting party: the Azure subscription the organization is bound to.

            - `type: optional "azure"`

              default: azure

            - `subscription_id: string`

          - `Gcp object`

            Asserting party: the GCP project the organization is bound to.

            - `type: optional "gcp"`

              default: gcp

            - `project_number: string`

          - `Oidc object`

            Asserting party: a customer-registered OIDC federation issuer.

            - `type: optional "oidc"`

              default: oidc

            - `issuer: optional string or null`

              The federation issuer's URL. Null when the presented credential failed verification.

        - `ip_address: optional string or null`

        - `subject: optional string or null`

          The provider's verified identifier for the caller; its form depends on the provider.

        - `user_agent: optional string or null`

      - `AttestedDeviceActor object`

        An attested mobile device authenticated via Apple App Attest.

        - `type: optional "attested_device_actor"`

          default: attested_device_actor

        - `external_client_id: string`

        - `kid_hash: string`

        - `ip_address: optional string or null`

        - `user_agent: optional string or null`

    - `resource_count: number`

      Number of distinct resources the member had shared that are still shared, counted up to a fixed limit, so a lower bound when `truncated` is true; it can exceed the number of IDs listed below.

    - `share_count: number`

      Number of shares kept across those resources (one per audience a resource is shared with), counted up to the same limit, so a lower bound when `truncated` is true.

    - `truncated: boolean`

      True when the ID lists do not include every still-shared resource or the counts stopped at their limit.

    - `user_id: string`

      Tagged ID of the member who left or was removed.

    - `id: optional string`

      Unique identifier for the activity e.g. 'activity_abcd1234'

    - `claude_chat_ids: optional array of string`

      Tagged IDs of chats among those resources.

    - `claude_project_ids: optional array of string`

      Tagged IDs of projects among those resources; the four ID lists hold at most the first 50 resources between them.

    - `created_at: optional string`

      When this activity occurred.

      format: date-time

    - `organization_id: optional string or null`

      Organization ID this activity is associated with

    - `organization_uuid: optional string or null`

      Organization UUID where the activity occurred. Null when the activity is not tied to an organization (for example, login and logout events or calls to the Compliance API).

    - `plugin_ids: optional array of string`

      Tagged IDs of plugins among those resources.

    - `skill_ids: optional array of string`

      Tagged IDs of skills among those resources.

  - `OrgUserTrustedDevicesRevoked object`

    An organization admin revoked a member's trusted devices and signed the member out of all active sessions.

    - `type: optional "org_user_trusted_devices_revoked"`

      default: org_user_trusted_devices_revoked

    - `actor: APIActor or UserActor or UnauthenticatedUserActor or 9 more`

      - `APIActor object`

        - `type: optional "api_actor"`

          default: api_actor

        - `api_key_id: string`

        - `ip_address: string`

        - `user_agent: string`

      - `UserActor object`

        - `type: optional "user_actor"`

          default: user_actor

        - `email_address: string`

          format: email

        - `ip_address: string`

        - `user_agent: string`

        - `user_id: string`

      - `UnauthenticatedUserActor object`

        - `type: optional "unauthenticated_user_actor"`

          default: unauthenticated_user_actor

        - `ip_address: string`

        - `user_agent: string`

        - `unauthenticated_email_address: optional string or null`

          format: email

      - `AnthropicActor object`

        - `type: optional "anthropic_actor"`

          default: anthropic_actor

        - `email_address: optional string or null`

          format: email

      - `SystemActor object`

        Automated background processing performed by Anthropic systems, acting
        without a user or customer credential.

        - `type: optional "system_actor"`

          default: system_actor

        - `service: optional string or null`

          Name of the automated process that performed the action, when known.

      - `AgentActor object`

        An agent acting under its own identity rather than a user's.

        - `type: optional "agent_actor"`

          default: agent_actor

        - `agent_id: string`

          The agent's ID, such as "cagt_01HX...".

      - `AdminAPIKeyActor object`

        - `type: optional "admin_api_key_actor"`

          default: admin_api_key_actor

        - `admin_api_key_id: string`

        - `ip_address: string`

        - `user_agent: string`

      - `ServiceAccountActor object`

        - `type: optional "service_account_actor"`

          default: service_account_actor

        - `ip_address: string`

        - `service_account_id: string`

        - `user_agent: string`

      - `ScimDirectorySyncActor object`

        - `type: optional "scim_directory_sync_actor"`

          default: scim_directory_sync_actor

        - `directory_id: string`

        - `workos_event_id: string`

        - `idp_connection_type: optional string or null`

      - `FederatedIdentityActor object`

        A federated external workload authenticated via a verified OIDC token.

        Carries the verified issuer, subject, and audience claims from the
        presented JWT.

        - `type: optional "federated_identity_actor"`

          default: federated_identity_actor

        - `issuer: string`

        - `subject: string`

        - `audience: optional array of string`

        - `ip_address: optional string or null`

        - `user_agent: optional string or null`

      - `FederatedActor object`

        An external identity asserted by a trusted provider — a cloud-provider
        gateway or a customer-registered federation issuer — acting without an
        Anthropic-provisioned account or service account.

        - `type: optional "federated_actor"`

          default: federated_actor

        - `provider: Aws or Azure or Gcp or Oidc`

          - `Aws object`

            Asserting party: the AWS account the organization is bound to.

            - `type: optional "aws"`

              default: aws

            - `account_id: string`

            - `signed_principal: string`

              The AWS-signed ARN of the IAM principal that requested the token.

          - `Azure object`

            Asserting party: the Azure subscription the organization is bound to.

            - `type: optional "azure"`

              default: azure

            - `subscription_id: string`

          - `Gcp object`

            Asserting party: the GCP project the organization is bound to.

            - `type: optional "gcp"`

              default: gcp

            - `project_number: string`

          - `Oidc object`

            Asserting party: a customer-registered OIDC federation issuer.

            - `type: optional "oidc"`

              default: oidc

            - `issuer: optional string or null`

              The federation issuer's URL. Null when the presented credential failed verification.

        - `ip_address: optional string or null`

        - `subject: optional string or null`

          The provider's verified identifier for the caller; its form depends on the provider.

        - `user_agent: optional string or null`

      - `AttestedDeviceActor object`

        An attested mobile device authenticated via Apple App Attest.

        - `type: optional "attested_device_actor"`

          default: attested_device_actor

        - `external_client_id: string`

        - `kid_hash: string`

        - `ip_address: optional string or null`

        - `user_agent: optional string or null`

    - `completed: boolean`

      Whether the operation completed fully. False records an attempt that revoked the counted credentials but failed before finishing.

    - `devices_revoked_count: number`

      Number of trusted devices revoked

    - `sessions_revoked_count: number`

      Number of active sessions the member was signed out of

    - `user_id: string`

      Tagged ID of the member whose trusted devices were revoked

    - `id: optional string`

      Unique identifier for the activity e.g. 'activity_abcd1234'

    - `created_at: optional string`

      When this activity occurred.

      format: date-time

    - `organization_id: optional string or null`

      Organization ID this activity is associated with

    - `organization_uuid: optional string or null`

      Organization UUID where the activity occurred. Null when the activity is not tied to an organization (for example, login and logout events or calls to the Compliance API).

  - `OrgUserViewed object`

    An organization user was viewed.

    - `type: optional "org_user_viewed"`

      default: org_user_viewed

    - `actor: APIActor or UserActor or UnauthenticatedUserActor or 9 more`

      - `APIActor object`

        - `type: optional "api_actor"`

          default: api_actor

        - `api_key_id: string`

        - `ip_address: string`

        - `user_agent: string`

      - `UserActor object`

        - `type: optional "user_actor"`

          default: user_actor

        - `email_address: string`

          format: email

        - `ip_address: string`

        - `user_agent: string`

        - `user_id: string`

      - `UnauthenticatedUserActor object`

        - `type: optional "unauthenticated_user_actor"`

          default: unauthenticated_user_actor

        - `ip_address: string`

        - `user_agent: string`

        - `unauthenticated_email_address: optional string or null`

          format: email

      - `AnthropicActor object`

        - `type: optional "anthropic_actor"`

          default: anthropic_actor

        - `email_address: optional string or null`

          format: email

      - `SystemActor object`

        Automated background processing performed by Anthropic systems, acting
        without a user or customer credential.

        - `type: optional "system_actor"`

          default: system_actor

        - `service: optional string or null`

          Name of the automated process that performed the action, when known.

      - `AgentActor object`

        An agent acting under its own identity rather than a user's.

        - `type: optional "agent_actor"`

          default: agent_actor

        - `agent_id: string`

          The agent's ID, such as "cagt_01HX...".

      - `AdminAPIKeyActor object`

        - `type: optional "admin_api_key_actor"`

          default: admin_api_key_actor

        - `admin_api_key_id: string`

        - `ip_address: string`

        - `user_agent: string`

      - `ServiceAccountActor object`

        - `type: optional "service_account_actor"`

          default: service_account_actor

        - `ip_address: string`

        - `service_account_id: string`

        - `user_agent: string`

      - `ScimDirectorySyncActor object`

        - `type: optional "scim_directory_sync_actor"`

          default: scim_directory_sync_actor

        - `directory_id: string`

        - `workos_event_id: string`

        - `idp_connection_type: optional string or null`

      - `FederatedIdentityActor object`

        A federated external workload authenticated via a verified OIDC token.

        Carries the verified issuer, subject, and audience claims from the
        presented JWT.

        - `type: optional "federated_identity_actor"`

          default: federated_identity_actor

        - `issuer: string`

        - `subject: string`

        - `audience: optional array of string`

        - `ip_address: optional string or null`

        - `user_agent: optional string or null`

      - `FederatedActor object`

        An external identity asserted by a trusted provider — a cloud-provider
        gateway or a customer-registered federation issuer — acting without an
        Anthropic-provisioned account or service account.

        - `type: optional "federated_actor"`

          default: federated_actor

        - `provider: Aws or Azure or Gcp or Oidc`

          - `Aws object`

            Asserting party: the AWS account the organization is bound to.

            - `type: optional "aws"`

              default: aws

            - `account_id: string`

            - `signed_principal: string`

              The AWS-signed ARN of the IAM principal that requested the token.

          - `Azure object`

            Asserting party: the Azure subscription the organization is bound to.

            - `type: optional "azure"`

              default: azure

            - `subscription_id: string`

          - `Gcp object`

            Asserting party: the GCP project the organization is bound to.

            - `type: optional "gcp"`

              default: gcp

            - `project_number: string`

          - `Oidc object`

            Asserting party: a customer-registered OIDC federation issuer.

            - `type: optional "oidc"`

              default: oidc

            - `issuer: optional string or null`

              The federation issuer's URL. Null when the presented credential failed verification.

        - `ip_address: optional string or null`

        - `subject: optional string or null`

          The provider's verified identifier for the caller; its form depends on the provider.

        - `user_agent: optional string or null`

      - `AttestedDeviceActor object`

        An attested mobile device authenticated via Apple App Attest.

        - `type: optional "attested_device_actor"`

          default: attested_device_actor

        - `external_client_id: string`

        - `kid_hash: string`

        - `ip_address: optional string or null`

        - `user_agent: optional string or null`

    - `user_id: string`

      Tagged ID of the viewed user

    - `id: optional string`

      Unique identifier for the activity e.g. 'activity_abcd1234'

    - `created_at: optional string`

      When this activity occurred.

      format: date-time

    - `organization_id: optional string or null`

      Organization ID this activity is associated with

    - `organization_uuid: optional string or null`

      Organization UUID where the activity occurred. Null when the activity is not tied to an organization (for example, login and logout events or calls to the Compliance API).

  - `OrgUsersListed object`

    Organization users were listed.

    - `type: optional "org_users_listed"`

      default: org_users_listed

    - `actor: APIActor or UserActor or UnauthenticatedUserActor or 9 more`

      - `APIActor object`

        - `type: optional "api_actor"`

          default: api_actor

        - `api_key_id: string`

        - `ip_address: string`

        - `user_agent: string`

      - `UserActor object`

        - `type: optional "user_actor"`

          default: user_actor

        - `email_address: string`

          format: email

        - `ip_address: string`

        - `user_agent: string`

        - `user_id: string`

      - `UnauthenticatedUserActor object`

        - `type: optional "unauthenticated_user_actor"`

          default: unauthenticated_user_actor

        - `ip_address: string`

        - `user_agent: string`

        - `unauthenticated_email_address: optional string or null`

          format: email

      - `AnthropicActor object`

        - `type: optional "anthropic_actor"`

          default: anthropic_actor

        - `email_address: optional string or null`

          format: email

      - `SystemActor object`

        Automated background processing performed by Anthropic systems, acting
        without a user or customer credential.

        - `type: optional "system_actor"`

          default: system_actor

        - `service: optional string or null`

          Name of the automated process that performed the action, when known.

      - `AgentActor object`

        An agent acting under its own identity rather than a user's.

        - `type: optional "agent_actor"`

          default: agent_actor

        - `agent_id: string`

          The agent's ID, such as "cagt_01HX...".

      - `AdminAPIKeyActor object`

        - `type: optional "admin_api_key_actor"`

          default: admin_api_key_actor

        - `admin_api_key_id: string`

        - `ip_address: string`

        - `user_agent: string`

      - `ServiceAccountActor object`

        - `type: optional "service_account_actor"`

          default: service_account_actor

        - `ip_address: string`

        - `service_account_id: string`

        - `user_agent: string`

      - `ScimDirectorySyncActor object`

        - `type: optional "scim_directory_sync_actor"`

          default: scim_directory_sync_actor

        - `directory_id: string`

        - `workos_event_id: string`

        - `idp_connection_type: optional string or null`

      - `FederatedIdentityActor object`

        A federated external workload authenticated via a verified OIDC token.

        Carries the verified issuer, subject, and audience claims from the
        presented JWT.

        - `type: optional "federated_identity_actor"`

          default: federated_identity_actor

        - `issuer: string`

        - `subject: string`

        - `audience: optional array of string`

        - `ip_address: optional string or null`

        - `user_agent: optional string or null`

      - `FederatedActor object`

        An external identity asserted by a trusted provider — a cloud-provider
        gateway or a customer-registered federation issuer — acting without an
        Anthropic-provisioned account or service account.

        - `type: optional "federated_actor"`

          default: federated_actor

        - `provider: Aws or Azure or Gcp or Oidc`

          - `Aws object`

            Asserting party: the AWS account the organization is bound to.

            - `type: optional "aws"`

              default: aws

            - `account_id: string`

            - `signed_principal: string`

              The AWS-signed ARN of the IAM principal that requested the token.

          - `Azure object`

            Asserting party: the Azure subscription the organization is bound to.

            - `type: optional "azure"`

              default: azure

            - `subscription_id: string`

          - `Gcp object`

            Asserting party: the GCP project the organization is bound to.

            - `type: optional "gcp"`

              default: gcp

            - `project_number: string`

          - `Oidc object`

            Asserting party: a customer-registered OIDC federation issuer.

            - `type: optional "oidc"`

              default: oidc

            - `issuer: optional string or null`

              The federation issuer's URL. Null when the presented credential failed verification.

        - `ip_address: optional string or null`

        - `subject: optional string or null`

          The provider's verified identifier for the caller; its form depends on the provider.

        - `user_agent: optional string or null`

      - `AttestedDeviceActor object`

        An attested mobile device authenticated via Apple App Attest.

        - `type: optional "attested_device_actor"`

          default: attested_device_actor

        - `external_client_id: string`

        - `kid_hash: string`

        - `ip_address: optional string or null`

        - `user_agent: optional string or null`

    - `id: optional string`

      Unique identifier for the activity e.g. 'activity_abcd1234'

    - `created_at: optional string`

      When this activity occurred.

      format: date-time

    - `organization_id: optional string or null`

      Organization ID this activity is associated with

    - `organization_uuid: optional string or null`

      Organization UUID where the activity occurred. Null when the activity is not tied to an organization (for example, login and logout events or calls to the Compliance API).

  - `OrgWarningAppealSubmitted object`

    A member sent Anthropic a request to review a usage policy warning.

    - `type: optional "org_warning_appeal_submitted"`

      default: org_warning_appeal_submitted

    - `actor: APIActor or UserActor or UnauthenticatedUserActor or 9 more`

      - `APIActor object`

        - `type: optional "api_actor"`

          default: api_actor

        - `api_key_id: string`

        - `ip_address: string`

        - `user_agent: string`

      - `UserActor object`

        - `type: optional "user_actor"`

          default: user_actor

        - `email_address: string`

          format: email

        - `ip_address: string`

        - `user_agent: string`

        - `user_id: string`

      - `UnauthenticatedUserActor object`

        - `type: optional "unauthenticated_user_actor"`

          default: unauthenticated_user_actor

        - `ip_address: string`

        - `user_agent: string`

        - `unauthenticated_email_address: optional string or null`

          format: email

      - `AnthropicActor object`

        - `type: optional "anthropic_actor"`

          default: anthropic_actor

        - `email_address: optional string or null`

          format: email

      - `SystemActor object`

        Automated background processing performed by Anthropic systems, acting
        without a user or customer credential.

        - `type: optional "system_actor"`

          default: system_actor

        - `service: optional string or null`

          Name of the automated process that performed the action, when known.

      - `AgentActor object`

        An agent acting under its own identity rather than a user's.

        - `type: optional "agent_actor"`

          default: agent_actor

        - `agent_id: string`

          The agent's ID, such as "cagt_01HX...".

      - `AdminAPIKeyActor object`

        - `type: optional "admin_api_key_actor"`

          default: admin_api_key_actor

        - `admin_api_key_id: string`

        - `ip_address: string`

        - `user_agent: string`

      - `ServiceAccountActor object`

        - `type: optional "service_account_actor"`

          default: service_account_actor

        - `ip_address: string`

        - `service_account_id: string`

        - `user_agent: string`

      - `ScimDirectorySyncActor object`

        - `type: optional "scim_directory_sync_actor"`

          default: scim_directory_sync_actor

        - `directory_id: string`

        - `workos_event_id: string`

        - `idp_connection_type: optional string or null`

      - `FederatedIdentityActor object`

        A federated external workload authenticated via a verified OIDC token.

        Carries the verified issuer, subject, and audience claims from the
        presented JWT.

        - `type: optional "federated_identity_actor"`

          default: federated_identity_actor

        - `issuer: string`

        - `subject: string`

        - `audience: optional array of string`

        - `ip_address: optional string or null`

        - `user_agent: optional string or null`

      - `FederatedActor object`

        An external identity asserted by a trusted provider — a cloud-provider
        gateway or a customer-registered federation issuer — acting without an
        Anthropic-provisioned account or service account.

        - `type: optional "federated_actor"`

          default: federated_actor

        - `provider: Aws or Azure or Gcp or Oidc`

          - `Aws object`

            Asserting party: the AWS account the organization is bound to.

            - `type: optional "aws"`

              default: aws

            - `account_id: string`

            - `signed_principal: string`

              The AWS-signed ARN of the IAM principal that requested the token.

          - `Azure object`

            Asserting party: the Azure subscription the organization is bound to.

            - `type: optional "azure"`

              default: azure

            - `subscription_id: string`

          - `Gcp object`

            Asserting party: the GCP project the organization is bound to.

            - `type: optional "gcp"`

              default: gcp

            - `project_number: string`

          - `Oidc object`

            Asserting party: a customer-registered OIDC federation issuer.

            - `type: optional "oidc"`

              default: oidc

            - `issuer: optional string or null`

              The federation issuer's URL. Null when the presented credential failed verification.

        - `ip_address: optional string or null`

        - `subject: optional string or null`

          The provider's verified identifier for the caller; its form depends on the provider.

        - `user_agent: optional string or null`

      - `AttestedDeviceActor object`

        An attested mobile device authenticated via Apple App Attest.

        - `type: optional "attested_device_actor"`

          default: attested_device_actor

        - `external_client_id: string`

        - `kid_hash: string`

        - `ip_address: optional string or null`

        - `user_agent: optional string or null`

    - `warning_appeal_id: string`

      Tagged ID of the request, e.g. "wapl_01HX...".

    - `id: optional string`

      Unique identifier for the activity e.g. 'activity_abcd1234'

    - `created_at: optional string`

      When this activity occurred.

      format: date-time

    - `organization_id: optional string or null`

      Organization ID this activity is associated with

    - `organization_uuid: optional string or null`

      Organization UUID where the activity occurred. Null when the activity is not tied to an organization (for example, login and logout events or calls to the Compliance API).

  - `OrgWorkAcrossAppsDisabled object`

    The organization's "Let Claude work across apps" setting was turned off.

    - `type: optional "org_work_across_apps_disabled"`

      default: org_work_across_apps_disabled

    - `actor: APIActor or UserActor or UnauthenticatedUserActor or 9 more`

      - `APIActor object`

        - `type: optional "api_actor"`

          default: api_actor

        - `api_key_id: string`

        - `ip_address: string`

        - `user_agent: string`

      - `UserActor object`

        - `type: optional "user_actor"`

          default: user_actor

        - `email_address: string`

          format: email

        - `ip_address: string`

        - `user_agent: string`

        - `user_id: string`

      - `UnauthenticatedUserActor object`

        - `type: optional "unauthenticated_user_actor"`

          default: unauthenticated_user_actor

        - `ip_address: string`

        - `user_agent: string`

        - `unauthenticated_email_address: optional string or null`

          format: email

      - `AnthropicActor object`

        - `type: optional "anthropic_actor"`

          default: anthropic_actor

        - `email_address: optional string or null`

          format: email

      - `SystemActor object`

        Automated background processing performed by Anthropic systems, acting
        without a user or customer credential.

        - `type: optional "system_actor"`

          default: system_actor

        - `service: optional string or null`

          Name of the automated process that performed the action, when known.

      - `AgentActor object`

        An agent acting under its own identity rather than a user's.

        - `type: optional "agent_actor"`

          default: agent_actor

        - `agent_id: string`

          The agent's ID, such as "cagt_01HX...".

      - `AdminAPIKeyActor object`

        - `type: optional "admin_api_key_actor"`

          default: admin_api_key_actor

        - `admin_api_key_id: string`

        - `ip_address: string`

        - `user_agent: string`

      - `ServiceAccountActor object`

        - `type: optional "service_account_actor"`

          default: service_account_actor

        - `ip_address: string`

        - `service_account_id: string`

        - `user_agent: string`

      - `ScimDirectorySyncActor object`

        - `type: optional "scim_directory_sync_actor"`

          default: scim_directory_sync_actor

        - `directory_id: string`

        - `workos_event_id: string`

        - `idp_connection_type: optional string or null`

      - `FederatedIdentityActor object`

        A federated external workload authenticated via a verified OIDC token.

        Carries the verified issuer, subject, and audience claims from the
        presented JWT.

        - `type: optional "federated_identity_actor"`

          default: federated_identity_actor

        - `issuer: string`

        - `subject: string`

        - `audience: optional array of string`

        - `ip_address: optional string or null`

        - `user_agent: optional string or null`

      - `FederatedActor object`

        An external identity asserted by a trusted provider — a cloud-provider
        gateway or a customer-registered federation issuer — acting without an
        Anthropic-provisioned account or service account.

        - `type: optional "federated_actor"`

          default: federated_actor

        - `provider: Aws or Azure or Gcp or Oidc`

          - `Aws object`

            Asserting party: the AWS account the organization is bound to.

            - `type: optional "aws"`

              default: aws

            - `account_id: string`

            - `signed_principal: string`

              The AWS-signed ARN of the IAM principal that requested the token.

          - `Azure object`

            Asserting party: the Azure subscription the organization is bound to.

            - `type: optional "azure"`

              default: azure

            - `subscription_id: string`

          - `Gcp object`

            Asserting party: the GCP project the organization is bound to.

            - `type: optional "gcp"`

              default: gcp

            - `project_number: string`

          - `Oidc object`

            Asserting party: a customer-registered OIDC federation issuer.

            - `type: optional "oidc"`

              default: oidc

            - `issuer: optional string or null`

              The federation issuer's URL. Null when the presented credential failed verification.

        - `ip_address: optional string or null`

        - `subject: optional string or null`

          The provider's verified identifier for the caller; its form depends on the provider.

        - `user_agent: optional string or null`

      - `AttestedDeviceActor object`

        An attested mobile device authenticated via Apple App Attest.

        - `type: optional "attested_device_actor"`

          default: attested_device_actor

        - `external_client_id: string`

        - `kid_hash: string`

        - `ip_address: optional string or null`

        - `user_agent: optional string or null`

    - `id: optional string`

      Unique identifier for the activity e.g. 'activity_abcd1234'

    - `created_at: optional string`

      When this activity occurred.

      format: date-time

    - `current_value: optional boolean or null`

      Setting value immediately after this change

    - `organization_id: optional string or null`

      Organization ID this activity is associated with

    - `organization_uuid: optional string or null`

      Organization UUID where the activity occurred. Null when the activity is not tied to an organization (for example, login and logout events or calls to the Compliance API).

    - `previous_value: optional boolean or null`

      Setting value immediately before this change

  - `OrgWorkAcrossAppsEnabled object`

    The organization's "Let Claude work across apps" setting was turned on.

    - `type: optional "org_work_across_apps_enabled"`

      default: org_work_across_apps_enabled

    - `actor: APIActor or UserActor or UnauthenticatedUserActor or 9 more`

      - `APIActor object`

        - `type: optional "api_actor"`

          default: api_actor

        - `api_key_id: string`

        - `ip_address: string`

        - `user_agent: string`

      - `UserActor object`

        - `type: optional "user_actor"`

          default: user_actor

        - `email_address: string`

          format: email

        - `ip_address: string`

        - `user_agent: string`

        - `user_id: string`

      - `UnauthenticatedUserActor object`

        - `type: optional "unauthenticated_user_actor"`

          default: unauthenticated_user_actor

        - `ip_address: string`

        - `user_agent: string`

        - `unauthenticated_email_address: optional string or null`

          format: email

      - `AnthropicActor object`

        - `type: optional "anthropic_actor"`

          default: anthropic_actor

        - `email_address: optional string or null`

          format: email

      - `SystemActor object`

        Automated background processing performed by Anthropic systems, acting
        without a user or customer credential.

        - `type: optional "system_actor"`

          default: system_actor

        - `service: optional string or null`

          Name of the automated process that performed the action, when known.

      - `AgentActor object`

        An agent acting under its own identity rather than a user's.

        - `type: optional "agent_actor"`

          default: agent_actor

        - `agent_id: string`

          The agent's ID, such as "cagt_01HX...".

      - `AdminAPIKeyActor object`

        - `type: optional "admin_api_key_actor"`

          default: admin_api_key_actor

        - `admin_api_key_id: string`

        - `ip_address: string`

        - `user_agent: string`

      - `ServiceAccountActor object`

        - `type: optional "service_account_actor"`

          default: service_account_actor

        - `ip_address: string`

        - `service_account_id: string`

        - `user_agent: string`

      - `ScimDirectorySyncActor object`

        - `type: optional "scim_directory_sync_actor"`

          default: scim_directory_sync_actor

        - `directory_id: string`

        - `workos_event_id: string`

        - `idp_connection_type: optional string or null`

      - `FederatedIdentityActor object`

        A federated external workload authenticated via a verified OIDC token.

        Carries the verified issuer, subject, and audience claims from the
        presented JWT.

        - `type: optional "federated_identity_actor"`

          default: federated_identity_actor

        - `issuer: string`

        - `subject: string`

        - `audience: optional array of string`

        - `ip_address: optional string or null`

        - `user_agent: optional string or null`

      - `FederatedActor object`

        An external identity asserted by a trusted provider — a cloud-provider
        gateway or a customer-registered federation issuer — acting without an
        Anthropic-provisioned account or service account.

        - `type: optional "federated_actor"`

          default: federated_actor

        - `provider: Aws or Azure or Gcp or Oidc`

          - `Aws object`

            Asserting party: the AWS account the organization is bound to.

            - `type: optional "aws"`

              default: aws

            - `account_id: string`

            - `signed_principal: string`

              The AWS-signed ARN of the IAM principal that requested the token.

          - `Azure object`

            Asserting party: the Azure subscription the organization is bound to.

            - `type: optional "azure"`

              default: azure

            - `subscription_id: string`

          - `Gcp object`

            Asserting party: the GCP project the organization is bound to.

            - `type: optional "gcp"`

              default: gcp

            - `project_number: string`

          - `Oidc object`

            Asserting party: a customer-registered OIDC federation issuer.

            - `type: optional "oidc"`

              default: oidc

            - `issuer: optional string or null`

              The federation issuer's URL. Null when the presented credential failed verification.

        - `ip_address: optional string or null`

        - `subject: optional string or null`

          The provider's verified identifier for the caller; its form depends on the provider.

        - `user_agent: optional string or null`

      - `AttestedDeviceActor object`

        An attested mobile device authenticated via Apple App Attest.

        - `type: optional "attested_device_actor"`

          default: attested_device_actor

        - `external_client_id: string`

        - `kid_hash: string`

        - `ip_address: optional string or null`

        - `user_agent: optional string or null`

    - `id: optional string`

      Unique identifier for the activity e.g. 'activity_abcd1234'

    - `created_at: optional string`

      When this activity occurred.

      format: date-time

    - `current_value: optional boolean or null`

      Setting value immediately after this change

    - `organization_id: optional string or null`

      Organization ID this activity is associated with

    - `organization_uuid: optional string or null`

      Organization UUID where the activity occurred. Null when the activity is not tied to an organization (for example, login and logout events or calls to the Compliance API).

    - `previous_value: optional boolean or null`

      Setting value immediately before this change

  - `OrgWorkspacePolicyUpdated object`

    An organization updated its Workspace Policy. Each member is included only when the organization is enabled for it.

    - `type: optional "org_workspace_policy_updated"`

      default: org_workspace_policy_updated

    - `actor: APIActor or UserActor or UnauthenticatedUserActor or 9 more`

      - `APIActor object`

        - `type: optional "api_actor"`

          default: api_actor

        - `api_key_id: string`

        - `ip_address: string`

        - `user_agent: string`

      - `UserActor object`

        - `type: optional "user_actor"`

          default: user_actor

        - `email_address: string`

          format: email

        - `ip_address: string`

        - `user_agent: string`

        - `user_id: string`

      - `UnauthenticatedUserActor object`

        - `type: optional "unauthenticated_user_actor"`

          default: unauthenticated_user_actor

        - `ip_address: string`

        - `user_agent: string`

        - `unauthenticated_email_address: optional string or null`

          format: email

      - `AnthropicActor object`

        - `type: optional "anthropic_actor"`

          default: anthropic_actor

        - `email_address: optional string or null`

          format: email

      - `SystemActor object`

        Automated background processing performed by Anthropic systems, acting
        without a user or customer credential.

        - `type: optional "system_actor"`

          default: system_actor

        - `service: optional string or null`

          Name of the automated process that performed the action, when known.

      - `AgentActor object`

        An agent acting under its own identity rather than a user's.

        - `type: optional "agent_actor"`

          default: agent_actor

        - `agent_id: string`

          The agent's ID, such as "cagt_01HX...".

      - `AdminAPIKeyActor object`

        - `type: optional "admin_api_key_actor"`

          default: admin_api_key_actor

        - `admin_api_key_id: string`

        - `ip_address: string`

        - `user_agent: string`

      - `ServiceAccountActor object`

        - `type: optional "service_account_actor"`

          default: service_account_actor

        - `ip_address: string`

        - `service_account_id: string`

        - `user_agent: string`

      - `ScimDirectorySyncActor object`

        - `type: optional "scim_directory_sync_actor"`

          default: scim_directory_sync_actor

        - `directory_id: string`

        - `workos_event_id: string`

        - `idp_connection_type: optional string or null`

      - `FederatedIdentityActor object`

        A federated external workload authenticated via a verified OIDC token.

        Carries the verified issuer, subject, and audience claims from the
        presented JWT.

        - `type: optional "federated_identity_actor"`

          default: federated_identity_actor

        - `issuer: string`

        - `subject: string`

        - `audience: optional array of string`

        - `ip_address: optional string or null`

        - `user_agent: optional string or null`

      - `FederatedActor object`

        An external identity asserted by a trusted provider — a cloud-provider
        gateway or a customer-registered federation issuer — acting without an
        Anthropic-provisioned account or service account.

        - `type: optional "federated_actor"`

          default: federated_actor

        - `provider: Aws or Azure or Gcp or Oidc`

          - `Aws object`

            Asserting party: the AWS account the organization is bound to.

            - `type: optional "aws"`

              default: aws

            - `account_id: string`

            - `signed_principal: string`

              The AWS-signed ARN of the IAM principal that requested the token.

          - `Azure object`

            Asserting party: the Azure subscription the organization is bound to.

            - `type: optional "azure"`

              default: azure

            - `subscription_id: string`

          - `Gcp object`

            Asserting party: the GCP project the organization is bound to.

            - `type: optional "gcp"`

              default: gcp

            - `project_number: string`

          - `Oidc object`

            Asserting party: a customer-registered OIDC federation issuer.

            - `type: optional "oidc"`

              default: oidc

            - `issuer: optional string or null`

              The federation issuer's URL. Null when the presented credential failed verification.

        - `ip_address: optional string or null`

        - `subject: optional string or null`

          The provider's verified identifier for the caller; its form depends on the provider.

        - `user_agent: optional string or null`

      - `AttestedDeviceActor object`

        An attested mobile device authenticated via Apple App Attest.

        - `type: optional "attested_device_actor"`

          default: attested_device_actor

        - `external_client_id: string`

        - `kid_hash: string`

        - `ip_address: optional string or null`

        - `user_agent: optional string or null`

    - `id: optional string`

      Unique identifier for the activity e.g. 'activity_abcd1234'

    - `created_at: optional string`

      When this activity occurred.

      format: date-time

    - `external_key: optional Optional or RequiredAny or RequiredSpecific or null`

      Whether a Workspace that retains inference data must have a customer-managed key, and which keys it may use, after the update

      - `Optional object`

        A Workspace does not have to have a customer-managed key.

        - `type: optional "optional"`

          default: optional

      - `RequiredAny object`

        A Workspace that retains inference data must have a customer-managed key; any key is allowed.

        - `type: optional "required_any"`

          default: required_any

      - `RequiredSpecific object`

        A Workspace that retains inference data must use a listed customer-managed key, or one bound to its user profile.

        - `type: optional "required_specific"`

          default: required_specific

        - `external_key_ids: optional array of string`

          Tagged IDs of the keys not bound to a user profile that a Workspace may use, in order

    - `human_review: optional Optional or RequiredEnabled or RequiredDisabled or null`

      Whether a Workspace that retains inference data must have human review on or off, after the update

      - `Optional object`

        A Workspace may have human review on or off.

        - `type: optional "optional"`

          default: optional

        - `default: "disabled" or "enabled" or "unspecified"`

          The policy's default human review setting, which neither restricts nor changes any Workspace

          - `"disabled"`

          - `"enabled"`

          - `"unspecified"`

      - `RequiredEnabled object`

        A Workspace that retains inference data must have human review on.

        - `type: optional "required_enabled"`

          default: required_enabled

      - `RequiredDisabled object`

        A Workspace that retains inference data must have human review off.

        - `type: optional "required_disabled"`

          default: required_disabled

    - `organization_id: optional string or null`

      Organization ID this activity is associated with

    - `organization_uuid: optional string or null`

      Organization UUID where the activity occurred. Null when the activity is not tied to an organization (for example, login and logout events or calls to the Compliance API).

    - `safeguards_storage: optional Optional or RequiredAny or RequiredSpecific or null`

      Whether a Workspace that retains inference data must keep its safeguards data in External Storage, and which storage it may use, after the update

      - `Optional object`

        A Workspace does not have to use External Storage for this purpose.

        - `type: optional "optional"`

          default: optional

      - `RequiredAny object`

        A Workspace that retains inference data must use External Storage for this purpose; any storage is allowed.

        - `type: optional "required_any"`

          default: required_any

      - `RequiredSpecific object`

        A Workspace that retains inference data must use listed External Storage for this purpose, or storage bound to its user profile.

        - `type: optional "required_specific"`

          default: required_specific

        - `external_storage_ids: optional array of string`

          Tagged IDs of the External Storage not bound to a user profile that a Workspace may use for this purpose, in order

    - `transcripts_storage: optional Optional or RequiredAny or RequiredSpecific or null`

      Whether a Workspace that retains inference data must keep copies of its transcripts and cases in External Storage, and which storage it may use, after the update

      - `Optional object`

        A Workspace does not have to use External Storage for this purpose.

        - `type: optional "optional"`

          default: optional

      - `RequiredAny object`

        A Workspace that retains inference data must use External Storage for this purpose; any storage is allowed.

        - `type: optional "required_any"`

          default: required_any

      - `RequiredSpecific object`

        A Workspace that retains inference data must use listed External Storage for this purpose, or storage bound to its user profile.

        - `type: optional "required_specific"`

          default: required_specific

        - `external_storage_ids: optional array of string`

          Tagged IDs of the External Storage not bound to a user profile that a Workspace may use for this purpose, in order

  - `OrganizationAddressUpdated object`

    The organization's billing or shipping address was updated.

    - `type: optional "organization_address_updated"`

      default: organization_address_updated

    - `actor: APIActor or UserActor or UnauthenticatedUserActor or 9 more`

      - `APIActor object`

        - `type: optional "api_actor"`

          default: api_actor

        - `api_key_id: string`

        - `ip_address: string`

        - `user_agent: string`

      - `UserActor object`

        - `type: optional "user_actor"`

          default: user_actor

        - `email_address: string`

          format: email

        - `ip_address: string`

        - `user_agent: string`

        - `user_id: string`

      - `UnauthenticatedUserActor object`

        - `type: optional "unauthenticated_user_actor"`

          default: unauthenticated_user_actor

        - `ip_address: string`

        - `user_agent: string`

        - `unauthenticated_email_address: optional string or null`

          format: email

      - `AnthropicActor object`

        - `type: optional "anthropic_actor"`

          default: anthropic_actor

        - `email_address: optional string or null`

          format: email

      - `SystemActor object`

        Automated background processing performed by Anthropic systems, acting
        without a user or customer credential.

        - `type: optional "system_actor"`

          default: system_actor

        - `service: optional string or null`

          Name of the automated process that performed the action, when known.

      - `AgentActor object`

        An agent acting under its own identity rather than a user's.

        - `type: optional "agent_actor"`

          default: agent_actor

        - `agent_id: string`

          The agent's ID, such as "cagt_01HX...".

      - `AdminAPIKeyActor object`

        - `type: optional "admin_api_key_actor"`

          default: admin_api_key_actor

        - `admin_api_key_id: string`

        - `ip_address: string`

        - `user_agent: string`

      - `ServiceAccountActor object`

        - `type: optional "service_account_actor"`

          default: service_account_actor

        - `ip_address: string`

        - `service_account_id: string`

        - `user_agent: string`

      - `ScimDirectorySyncActor object`

        - `type: optional "scim_directory_sync_actor"`

          default: scim_directory_sync_actor

        - `directory_id: string`

        - `workos_event_id: string`

        - `idp_connection_type: optional string or null`

      - `FederatedIdentityActor object`

        A federated external workload authenticated via a verified OIDC token.

        Carries the verified issuer, subject, and audience claims from the
        presented JWT.

        - `type: optional "federated_identity_actor"`

          default: federated_identity_actor

        - `issuer: string`

        - `subject: string`

        - `audience: optional array of string`

        - `ip_address: optional string or null`

        - `user_agent: optional string or null`

      - `FederatedActor object`

        An external identity asserted by a trusted provider — a cloud-provider
        gateway or a customer-registered federation issuer — acting without an
        Anthropic-provisioned account or service account.

        - `type: optional "federated_actor"`

          default: federated_actor

        - `provider: Aws or Azure or Gcp or Oidc`

          - `Aws object`

            Asserting party: the AWS account the organization is bound to.

            - `type: optional "aws"`

              default: aws

            - `account_id: string`

            - `signed_principal: string`

              The AWS-signed ARN of the IAM principal that requested the token.

          - `Azure object`

            Asserting party: the Azure subscription the organization is bound to.

            - `type: optional "azure"`

              default: azure

            - `subscription_id: string`

          - `Gcp object`

            Asserting party: the GCP project the organization is bound to.

            - `type: optional "gcp"`

              default: gcp

            - `project_number: string`

          - `Oidc object`

            Asserting party: a customer-registered OIDC federation issuer.

            - `type: optional "oidc"`

              default: oidc

            - `issuer: optional string or null`

              The federation issuer's URL. Null when the presented credential failed verification.

        - `ip_address: optional string or null`

        - `subject: optional string or null`

          The provider's verified identifier for the caller; its form depends on the provider.

        - `user_agent: optional string or null`

      - `AttestedDeviceActor object`

        An attested mobile device authenticated via Apple App Attest.

        - `type: optional "attested_device_actor"`

          default: attested_device_actor

        - `external_client_id: string`

        - `kid_hash: string`

        - `ip_address: optional string or null`

        - `user_agent: optional string or null`

    - `id: optional string`

      Unique identifier for the activity e.g. 'activity_abcd1234'

    - `billing_address_updated: optional boolean or null`

      Whether the billing address was updated.

    - `billing_name_updated: optional boolean or null`

      Whether the billing name was updated.

    - `created_at: optional string`

      When this activity occurred.

      format: date-time

    - `organization_id: optional string or null`

      Organization ID this activity is associated with

    - `organization_uuid: optional string or null`

      Organization UUID where the activity occurred. Null when the activity is not tied to an organization (for example, login and logout events or calls to the Compliance API).

    - `shipping_address_updated: optional boolean or null`

      Whether the shipping address was updated.

    - `shipping_name_updated: optional boolean or null`

      Whether the shipping name was updated.

  - `OrganizationIconDeleted object`

    Organization's custom icon deleted.

    - `type: optional "organization_icon_deleted"`

      default: organization_icon_deleted

    - `actor: APIActor or UserActor or UnauthenticatedUserActor or 9 more`

      - `APIActor object`

        - `type: optional "api_actor"`

          default: api_actor

        - `api_key_id: string`

        - `ip_address: string`

        - `user_agent: string`

      - `UserActor object`

        - `type: optional "user_actor"`

          default: user_actor

        - `email_address: string`

          format: email

        - `ip_address: string`

        - `user_agent: string`

        - `user_id: string`

      - `UnauthenticatedUserActor object`

        - `type: optional "unauthenticated_user_actor"`

          default: unauthenticated_user_actor

        - `ip_address: string`

        - `user_agent: string`

        - `unauthenticated_email_address: optional string or null`

          format: email

      - `AnthropicActor object`

        - `type: optional "anthropic_actor"`

          default: anthropic_actor

        - `email_address: optional string or null`

          format: email

      - `SystemActor object`

        Automated background processing performed by Anthropic systems, acting
        without a user or customer credential.

        - `type: optional "system_actor"`

          default: system_actor

        - `service: optional string or null`

          Name of the automated process that performed the action, when known.

      - `AgentActor object`

        An agent acting under its own identity rather than a user's.

        - `type: optional "agent_actor"`

          default: agent_actor

        - `agent_id: string`

          The agent's ID, such as "cagt_01HX...".

      - `AdminAPIKeyActor object`

        - `type: optional "admin_api_key_actor"`

          default: admin_api_key_actor

        - `admin_api_key_id: string`

        - `ip_address: string`

        - `user_agent: string`

      - `ServiceAccountActor object`

        - `type: optional "service_account_actor"`

          default: service_account_actor

        - `ip_address: string`

        - `service_account_id: string`

        - `user_agent: string`

      - `ScimDirectorySyncActor object`

        - `type: optional "scim_directory_sync_actor"`

          default: scim_directory_sync_actor

        - `directory_id: string`

        - `workos_event_id: string`

        - `idp_connection_type: optional string or null`

      - `FederatedIdentityActor object`

        A federated external workload authenticated via a verified OIDC token.

        Carries the verified issuer, subject, and audience claims from the
        presented JWT.

        - `type: optional "federated_identity_actor"`

          default: federated_identity_actor

        - `issuer: string`

        - `subject: string`

        - `audience: optional array of string`

        - `ip_address: optional string or null`

        - `user_agent: optional string or null`

      - `FederatedActor object`

        An external identity asserted by a trusted provider — a cloud-provider
        gateway or a customer-registered federation issuer — acting without an
        Anthropic-provisioned account or service account.

        - `type: optional "federated_actor"`

          default: federated_actor

        - `provider: Aws or Azure or Gcp or Oidc`

          - `Aws object`

            Asserting party: the AWS account the organization is bound to.

            - `type: optional "aws"`

              default: aws

            - `account_id: string`

            - `signed_principal: string`

              The AWS-signed ARN of the IAM principal that requested the token.

          - `Azure object`

            Asserting party: the Azure subscription the organization is bound to.

            - `type: optional "azure"`

              default: azure

            - `subscription_id: string`

          - `Gcp object`

            Asserting party: the GCP project the organization is bound to.

            - `type: optional "gcp"`

              default: gcp

            - `project_number: string`

          - `Oidc object`

            Asserting party: a customer-registered OIDC federation issuer.

            - `type: optional "oidc"`

              default: oidc

            - `issuer: optional string or null`

              The federation issuer's URL. Null when the presented credential failed verification.

        - `ip_address: optional string or null`

        - `subject: optional string or null`

          The provider's verified identifier for the caller; its form depends on the provider.

        - `user_agent: optional string or null`

      - `AttestedDeviceActor object`

        An attested mobile device authenticated via Apple App Attest.

        - `type: optional "attested_device_actor"`

          default: attested_device_actor

        - `external_client_id: string`

        - `kid_hash: string`

        - `ip_address: optional string or null`

        - `user_agent: optional string or null`

    - `id: optional string`

      Unique identifier for the activity e.g. 'activity_abcd1234'

    - `created_at: optional string`

      When this activity occurred.

      format: date-time

    - `organization_id: optional string or null`

      Organization ID this activity is associated with

    - `organization_uuid: optional string or null`

      Organization UUID where the activity occurred. Null when the activity is not tied to an organization (for example, login and logout events or calls to the Compliance API).

  - `OrganizationIconUpdated object`

    Organization's custom icon uploaded or replaced.

    - `type: optional "organization_icon_updated"`

      default: organization_icon_updated

    - `actor: APIActor or UserActor or UnauthenticatedUserActor or 9 more`

      - `APIActor object`

        - `type: optional "api_actor"`

          default: api_actor

        - `api_key_id: string`

        - `ip_address: string`

        - `user_agent: string`

      - `UserActor object`

        - `type: optional "user_actor"`

          default: user_actor

        - `email_address: string`

          format: email

        - `ip_address: string`

        - `user_agent: string`

        - `user_id: string`

      - `UnauthenticatedUserActor object`

        - `type: optional "unauthenticated_user_actor"`

          default: unauthenticated_user_actor

        - `ip_address: string`

        - `user_agent: string`

        - `unauthenticated_email_address: optional string or null`

          format: email

      - `AnthropicActor object`

        - `type: optional "anthropic_actor"`

          default: anthropic_actor

        - `email_address: optional string or null`

          format: email

      - `SystemActor object`

        Automated background processing performed by Anthropic systems, acting
        without a user or customer credential.

        - `type: optional "system_actor"`

          default: system_actor

        - `service: optional string or null`

          Name of the automated process that performed the action, when known.

      - `AgentActor object`

        An agent acting under its own identity rather than a user's.

        - `type: optional "agent_actor"`

          default: agent_actor

        - `agent_id: string`

          The agent's ID, such as "cagt_01HX...".

      - `AdminAPIKeyActor object`

        - `type: optional "admin_api_key_actor"`

          default: admin_api_key_actor

        - `admin_api_key_id: string`

        - `ip_address: string`

        - `user_agent: string`

      - `ServiceAccountActor object`

        - `type: optional "service_account_actor"`

          default: service_account_actor

        - `ip_address: string`

        - `service_account_id: string`

        - `user_agent: string`

      - `ScimDirectorySyncActor object`

        - `type: optional "scim_directory_sync_actor"`

          default: scim_directory_sync_actor

        - `directory_id: string`

        - `workos_event_id: string`

        - `idp_connection_type: optional string or null`

      - `FederatedIdentityActor object`

        A federated external workload authenticated via a verified OIDC token.

        Carries the verified issuer, subject, and audience claims from the
        presented JWT.

        - `type: optional "federated_identity_actor"`

          default: federated_identity_actor

        - `issuer: string`

        - `subject: string`

        - `audience: optional array of string`

        - `ip_address: optional string or null`

        - `user_agent: optional string or null`

      - `FederatedActor object`

        An external identity asserted by a trusted provider — a cloud-provider
        gateway or a customer-registered federation issuer — acting without an
        Anthropic-provisioned account or service account.

        - `type: optional "federated_actor"`

          default: federated_actor

        - `provider: Aws or Azure or Gcp or Oidc`

          - `Aws object`

            Asserting party: the AWS account the organization is bound to.

            - `type: optional "aws"`

              default: aws

            - `account_id: string`

            - `signed_principal: string`

              The AWS-signed ARN of the IAM principal that requested the token.

          - `Azure object`

            Asserting party: the Azure subscription the organization is bound to.

            - `type: optional "azure"`

              default: azure

            - `subscription_id: string`

          - `Gcp object`

            Asserting party: the GCP project the organization is bound to.

            - `type: optional "gcp"`

              default: gcp

            - `project_number: string`

          - `Oidc object`

            Asserting party: a customer-registered OIDC federation issuer.

            - `type: optional "oidc"`

              default: oidc

            - `issuer: optional string or null`

              The federation issuer's URL. Null when the presented credential failed verification.

        - `ip_address: optional string or null`

        - `subject: optional string or null`

          The provider's verified identifier for the caller; its form depends on the provider.

        - `user_agent: optional string or null`

      - `AttestedDeviceActor object`

        An attested mobile device authenticated via Apple App Attest.

        - `type: optional "attested_device_actor"`

          default: attested_device_actor

        - `external_client_id: string`

        - `kid_hash: string`

        - `ip_address: optional string or null`

        - `user_agent: optional string or null`

    - `id: optional string`

      Unique identifier for the activity e.g. 'activity_abcd1234'

    - `created_at: optional string`

      When this activity occurred.

      format: date-time

    - `organization_id: optional string or null`

      Organization ID this activity is associated with

    - `organization_uuid: optional string or null`

      Organization UUID where the activity occurred. Null when the activity is not tied to an organization (for example, login and logout events or calls to the Compliance API).

  - `ClaudeOrganizationSettingsUpdated object`

    Organization settings were updated.

    - `type: optional "claude_organization_settings_updated"`

      default: claude_organization_settings_updated

    - `actor: APIActor or UserActor or UnauthenticatedUserActor or 9 more`

      - `APIActor object`

        - `type: optional "api_actor"`

          default: api_actor

        - `api_key_id: string`

        - `ip_address: string`

        - `user_agent: string`

      - `UserActor object`

        - `type: optional "user_actor"`

          default: user_actor

        - `email_address: string`

          format: email

        - `ip_address: string`

        - `user_agent: string`

        - `user_id: string`

      - `UnauthenticatedUserActor object`

        - `type: optional "unauthenticated_user_actor"`

          default: unauthenticated_user_actor

        - `ip_address: string`

        - `user_agent: string`

        - `unauthenticated_email_address: optional string or null`

          format: email

      - `AnthropicActor object`

        - `type: optional "anthropic_actor"`

          default: anthropic_actor

        - `email_address: optional string or null`

          format: email

      - `SystemActor object`

        Automated background processing performed by Anthropic systems, acting
        without a user or customer credential.

        - `type: optional "system_actor"`

          default: system_actor

        - `service: optional string or null`

          Name of the automated process that performed the action, when known.

      - `AgentActor object`

        An agent acting under its own identity rather than a user's.

        - `type: optional "agent_actor"`

          default: agent_actor

        - `agent_id: string`

          The agent's ID, such as "cagt_01HX...".

      - `AdminAPIKeyActor object`

        - `type: optional "admin_api_key_actor"`

          default: admin_api_key_actor

        - `admin_api_key_id: string`

        - `ip_address: string`

        - `user_agent: string`

      - `ServiceAccountActor object`

        - `type: optional "service_account_actor"`

          default: service_account_actor

        - `ip_address: string`

        - `service_account_id: string`

        - `user_agent: string`

      - `ScimDirectorySyncActor object`

        - `type: optional "scim_directory_sync_actor"`

          default: scim_directory_sync_actor

        - `directory_id: string`

        - `workos_event_id: string`

        - `idp_connection_type: optional string or null`

      - `FederatedIdentityActor object`

        A federated external workload authenticated via a verified OIDC token.

        Carries the verified issuer, subject, and audience claims from the
        presented JWT.

        - `type: optional "federated_identity_actor"`

          default: federated_identity_actor

        - `issuer: string`

        - `subject: string`

        - `audience: optional array of string`

        - `ip_address: optional string or null`

        - `user_agent: optional string or null`

      - `FederatedActor object`

        An external identity asserted by a trusted provider — a cloud-provider
        gateway or a customer-registered federation issuer — acting without an
        Anthropic-provisioned account or service account.

        - `type: optional "federated_actor"`

          default: federated_actor

        - `provider: Aws or Azure or Gcp or Oidc`

          - `Aws object`

            Asserting party: the AWS account the organization is bound to.

            - `type: optional "aws"`

              default: aws

            - `account_id: string`

            - `signed_principal: string`

              The AWS-signed ARN of the IAM principal that requested the token.

          - `Azure object`

            Asserting party: the Azure subscription the organization is bound to.

            - `type: optional "azure"`

              default: azure

            - `subscription_id: string`

          - `Gcp object`

            Asserting party: the GCP project the organization is bound to.

            - `type: optional "gcp"`

              default: gcp

            - `project_number: string`

          - `Oidc object`

            Asserting party: a customer-registered OIDC federation issuer.

            - `type: optional "oidc"`

              default: oidc

            - `issuer: optional string or null`

              The federation issuer's URL. Null when the presented credential failed verification.

        - `ip_address: optional string or null`

        - `subject: optional string or null`

          The provider's verified identifier for the caller; its form depends on the provider.

        - `user_agent: optional string or null`

      - `AttestedDeviceActor object`

        An attested mobile device authenticated via Apple App Attest.

        - `type: optional "attested_device_actor"`

          default: attested_device_actor

        - `external_client_id: string`

        - `kid_hash: string`

        - `ip_address: optional string or null`

        - `user_agent: optional string or null`

    - `updates: array of Name or Capabilities or RedactContent or 187 more`

      - `Name object`

        The organization name setting was changed.

        - `type: optional "name"`

          default: name

        - `current_value: optional string or null`

          Setting value immediately after this change

        - `previous_value: optional string or null`

          Setting value immediately before this change

      - `Capabilities object`

        The organization capabilities setting was changed.

        - `type: optional "capabilities"`

          default: capabilities

        - `current_value: optional array of string or null`

          Setting value immediately after this change

        - `previous_value: optional array of string or null`

          Setting value immediately before this change

      - `RedactContent object`

        The organization content-redaction setting was changed.

        - `type: optional "redact_content"`

          default: redact_content

        - `current_value: optional boolean or null`

          Setting value immediately after this change

        - `previous_value: optional boolean or null`

          Setting value immediately before this change

      - `PublicProjectsEnabled object`

        The public projects setting was changed for the organization.

        - `type: optional "public_projects_enabled"`

          default: public_projects_enabled

        - `current_value: optional boolean or null`

          Setting value immediately after this change

        - `previous_value: optional boolean or null`

          Setting value immediately before this change

      - `WebSearchEnabled object`

        The web search setting was changed.

        - `type: optional "web_search_enabled"`

          default: web_search_enabled

        - `current_value: optional boolean or null`

          Setting value immediately after this change

        - `previous_value: optional boolean or null`

          Setting value immediately before this change

      - `GeolocationEnabled object`

        The geolocation setting was changed.

        - `type: optional "geolocation_enabled"`

          default: geolocation_enabled

        - `current_value: optional boolean or null`

          Setting value immediately after this change

        - `previous_value: optional boolean or null`

          Setting value immediately before this change

      - `EnabledSaffron object`

        The memory setting was changed for the organization.

        - `type: optional "enabled_saffron"`

          default: enabled_saffron

        - `current_value: optional boolean or null`

          Setting value immediately after this change

        - `previous_value: optional boolean or null`

          Setting value immediately before this change

      - `DataRetentionPeriods object`

        The data retention periods setting was changed for the organization.

        - `type: optional "data_retention_periods"`

          default: data_retention_periods

        - `current_value: optional array of object or null`

          Setting value immediately after this change

          - `data_type: "all" or "artifact_private" or "artifact_shared" or 2 more`

            - `"all"`

            - `"artifact_private"`

            - `"artifact_shared"`

            - `"chat"`

            - `"project"`

          - `duration: number`

            minimum: -2147483648, maximum: 2147483647

          - `timescale: "day" or "indefinite" or "month"`

            - `"day"`

            - `"indefinite"`

            - `"month"`

        - `previous_value: optional array of object or null`

          Setting value immediately before this change

          - `data_type: "all" or "artifact_private" or "artifact_shared" or 2 more`

            - `"all"`

            - `"artifact_private"`

            - `"artifact_shared"`

            - `"chat"`

            - `"project"`

          - `duration: number`

            minimum: -2147483648, maximum: 2147483647

          - `timescale: "day" or "indefinite" or "month"`

            - `"day"`

            - `"indefinite"`

            - `"month"`

      - `MembersLimit object`

        The members limit setting was changed for the organization.

        - `type: optional "members_limit"`

          default: members_limit

        - `current_value: optional number or null`

          Setting value immediately after this change

        - `previous_value: optional number or null`

          Setting value immediately before this change

      - `ClaudeAPIInArtifactsEnabled object`

        The Claude API in Artifacts setting was changed.

        - `type: optional "claude_api_in_artifacts_enabled"`

          default: claude_api_in_artifacts_enabled

        - `current_value: optional boolean or null`

          Setting value immediately after this change

        - `previous_value: optional boolean or null`

          Setting value immediately before this change

      - `SupportContactMode object`

        The support contact routing mode setting was changed for the organization.

        - `type: optional "support_contact_mode"`

          default: support_contact_mode

        - `current_value: optional "ai_support_only" or "human_support_restricted" or "unspecified" or null`

          Setting value immediately after this change

          - `"ai_support_only"`

          - `"human_support_restricted"`

          - `"unspecified"`

        - `previous_value: optional "ai_support_only" or "human_support_restricted" or "unspecified" or null`

          Setting value immediately before this change

          - `"ai_support_only"`

          - `"human_support_restricted"`

          - `"unspecified"`

      - `SupportContactAlwaysIncludeAdminsOwners object`

        The support contact always-include-admins-owners setting was changed for the organization.

        - `type: optional "support_contact_always_include_admins_owners"`

          default: support_contact_always_include_admins_owners

        - `current_value: optional boolean or null`

          Setting value immediately after this change

        - `previous_value: optional boolean or null`

          Setting value immediately before this change

      - `SupportContactDesignatedGroups object`

        The support contact designated groups setting was changed for the organization.

        - `type: optional "support_contact_designated_groups"`

          default: support_contact_designated_groups

        - `current_value: optional array of string or null`

          Setting value immediately after this change

        - `previous_value: optional array of string or null`

          Setting value immediately before this change

      - `SubscriptionItemQuotas object`

        The organization's subscription seat quotas were changed.

        - `type: optional "subscription_item_quotas"`

          default: subscription_item_quotas

        - `current_value: optional map[number] or null`

          Seat-type to quantity mapping immediately after this change. A null quantity means the item is unlimited/unmetered.

        - `previous_value: optional map[number] or null`

          Seat-type to quantity mapping immediately before this change. A null quantity means the item was unlimited/unmetered.

      - `MembersBulkSeatTierAssignment object`

        All organization members were assigned the specified seat tier.

        - `type: optional "members_bulk_seat_tier_assignment"`

          default: members_bulk_seat_tier_assignment

        - `current_value: optional string or null`

          The seat tier every member was assigned to

        - `member_count: optional number or null`

          Number of members whose seat tier was changed

        - `previous_value: optional string or null`

          Not populated; members may have held differing seat tiers before the bulk assignment

      - `ClaudeCodeWebEnabled object`

        The Claude Code cloud sessions setting was changed for the organization.

        - `type: optional "claude_code_web_enabled"`

          default: claude_code_web_enabled

        - `current_value: optional boolean or null`

          Setting value immediately after this change

        - `previous_value: optional boolean or null`

          Setting value immediately before this change

      - `ClaudeCodeDesktopBypassPermissionsEnabled object`

        The Claude Code Desktop bypass-permissions mode setting was changed for the organization.

        - `type: optional "claude_code_desktop_bypass_permissions_enabled"`

          default: claude_code_desktop_bypass_permissions_enabled

        - `current_value: optional boolean or null`

          Setting value immediately after this change

        - `previous_value: optional boolean or null`

          Setting value immediately before this change

      - `ClaudeCodeDesktopAutoPermissionsEnabled object`

        The Claude Code Desktop auto-permissions mode setting was changed for the organization.

        - `type: optional "claude_code_desktop_auto_permissions_enabled"`

          default: claude_code_desktop_auto_permissions_enabled

        - `current_value: optional boolean or null`

          Setting value immediately after this change

        - `previous_value: optional boolean or null`

          Setting value immediately before this change

      - `SkillsEnabled object`

        The Claude.ai skills setting was changed for the organization.

        - `type: optional "skills_enabled"`

          default: skills_enabled

        - `current_value: optional boolean or null`

          Setting value immediately after this change

        - `previous_value: optional boolean or null`

          Setting value immediately before this change

      - `WorkbenchCompletionFeedbackEnabled object`

        The Workbench completion feedback setting was changed for the organization.

        - `type: optional "workbench_completion_feedback_enabled"`

          default: workbench_completion_feedback_enabled

        - `current_value: optional boolean or null`

          Setting value immediately after this change

        - `previous_value: optional boolean or null`

          Setting value immediately before this change

      - `ClaudeAICompletionFeedbackEnabled object`

        The Claude.ai completion feedback setting was changed for the organization.

        - `type: optional "claude_ai_completion_feedback_enabled"`

          default: claude_ai_completion_feedback_enabled

        - `current_value: optional boolean or null`

          Setting value immediately after this change

        - `previous_value: optional boolean or null`

          Setting value immediately before this change

      - `ClaudeAIIntegrationSharingEnabled object`

        The Claude.ai integration sharing setting was changed for the organization.

        - `type: optional "claude_ai_integration_sharing_enabled"`

          default: claude_ai_integration_sharing_enabled

        - `current_value: optional boolean or null`

          Setting value immediately after this change

        - `previous_value: optional boolean or null`

          Setting value immediately before this change

      - `ClaudeAIChatSharingEnabled object`

        The Claude.ai chat sharing setting was changed for the organization.

        - `type: optional "claude_ai_chat_sharing_enabled"`

          default: claude_ai_chat_sharing_enabled

        - `current_value: optional boolean or null`

          Setting value immediately after this change

        - `previous_value: optional boolean or null`

          Setting value immediately before this change

      - `ClaudeAIChatExternalSharingEnabled object`

        The Claude.ai external chat sharing setting (inviting addresses outside the organization) was changed for the organization.

        - `type: optional "claude_ai_chat_external_sharing_enabled"`

          default: claude_ai_chat_external_sharing_enabled

        - `current_value: optional boolean or null`

          Setting value immediately after this change

        - `previous_value: optional boolean or null`

          Setting value immediately before this change

      - `ClaudeAICcrSharingEnabled object`

        The Claude.ai remote Claude Code session sharing setting was changed for the organization.

        - `type: optional "claude_ai_ccr_sharing_enabled"`

          default: claude_ai_ccr_sharing_enabled

        - `current_value: optional boolean or null`

          Setting value immediately after this change

        - `previous_value: optional boolean or null`

          Setting value immediately before this change

      - `ClaudeAICcrSupportSharingEnabled object`

        The Anthropic support access setting for Claude Code sessions was changed for the organization.

        - `type: optional "claude_ai_ccr_support_sharing_enabled"`

          default: claude_ai_ccr_support_sharing_enabled

        - `current_value: optional boolean or null`

          Setting value immediately after this change

        - `previous_value: optional boolean or null`

          Setting value immediately before this change

      - `BatchesDownloadUiVisibility object`

        The batches download UI visibility setting was changed for the organization.

        - `type: optional "batches_download_ui_visibility"`

          default: batches_download_ui_visibility

        - `current_value: optional "all" or "none" or "selected" or "unspecified" or null`

          Setting value immediately after this change

          - `"all"`

          - `"none"`

          - `"selected"`

          - `"unspecified"`

        - `previous_value: optional "all" or "none" or "selected" or "unspecified" or null`

          Setting value immediately before this change

          - `"all"`

          - `"none"`

          - `"selected"`

          - `"unspecified"`

      - `AllowedInviteDomains object`

        The allowed invite domains setting was changed for the organization.

        - `type: optional "allowed_invite_domains"`

          default: allowed_invite_domains

        - `current_value: optional array of string or null`

          Setting value immediately after this change

        - `previous_value: optional array of string or null`

          Setting value immediately before this change

      - `WebSearchAPISettings object`

        The web search API setting was changed for the organization.

        - `type: optional "web_search_api_settings"`

          default: web_search_api_settings

        - `current_value: optional object or null`

          Setting value immediately after this change

          - `domain_filters: object or null`

            Allowed/blocked domain filters shared by web_search and web_fetch tools.

            - `allowed_domains: optional array of string or null`

            - `blocked_domains: optional array of string or null`

          - `is_enabled: boolean`

        - `previous_value: optional object or null`

          Setting value immediately before this change

          - `domain_filters: object or null`

            Allowed/blocked domain filters shared by web_search and web_fetch tools.

            - `allowed_domains: optional array of string or null`

            - `blocked_domains: optional array of string or null`

          - `is_enabled: boolean`

      - `WebFetchAPISettings object`

        The web fetch API setting was changed for the organization.

        - `type: optional "web_fetch_api_settings"`

          default: web_fetch_api_settings

        - `current_value: optional object or null`

          Setting value immediately after this change

          - `domain_filters: object or null`

            Allowed/blocked domain filters shared by web_search and web_fetch tools.

            - `allowed_domains: optional array of string or null`

            - `blocked_domains: optional array of string or null`

          - `is_enabled: boolean`

        - `previous_value: optional object or null`

          Setting value immediately before this change

          - `domain_filters: object or null`

            Allowed/blocked domain filters shared by web_search and web_fetch tools.

            - `allowed_domains: optional array of string or null`

            - `blocked_domains: optional array of string or null`

          - `is_enabled: boolean`

      - `DefaultWorkspaceSettings object`

        The default workspace setting was changed for the organization.

        - `type: optional "default_workspace_settings"`

          default: default_workspace_settings

        - `current_value: optional object or null`

          Setting value immediately after this change

          - `enable_api_keys: optional boolean`

            default: true

        - `previous_value: optional object or null`

          Setting value immediately before this change

          - `enable_api_keys: optional boolean`

            default: true

      - `BatchesDownloadUiEnabledWorkspaceIDs object`

        The batches download UI enabled workspace IDs setting was changed for the organization.

        - `type: optional "batches_download_ui_enabled_workspace_ids"`

          default: batches_download_ui_enabled_workspace_ids

        - `current_value: optional array of string or null`

          Setting value immediately after this change

        - `previous_value: optional array of string or null`

          Setting value immediately before this change

      - `ClaudeCodeManagedSettings object`

        The organization's Claude Code managed settings were changed.

        The settings' contents are not returned: `previous_value` and
        `current_value` are always null. When present, `settings_uuid`,
        `previous_version` and `current_version` identify the settings and
        their version numbers before and after the change.

        - `type: optional "claude_code_managed_settings"`

          default: claude_code_managed_settings

        - `current_value: optional map[unknown] or null`

        - `current_version: optional number or null`

        - `previous_value: optional map[unknown] or null`

        - `previous_version: optional number or null`

        - `settings_uuid: optional string or null`

      - `AccountSessionDurationSeconds object`

        Tracks changes to the enterprise account session duration setting (in seconds).

        - `type: optional "account_session_duration_seconds"`

          default: account_session_duration_seconds

        - `current_value: optional number or null`

          Setting value immediately after this change

        - `previous_value: optional number or null`

          Setting value immediately before this change

      - `VcsConnections object`

        Tracks changes to VCS (GitHub, etc.) organization connections.

        - `type: optional "vcs_connections"`

          default: vcs_connections

        - `current_value: optional array of object or null`

          Setting value immediately after this change

          - `type: "github"`

            Supported Version Control System providers.

          - `org_name: string`

          - `metadata: optional map[string] or null`

          - `org_id: optional string or null`

        - `previous_value: optional array of object or null`

          Setting value immediately before this change

          - `type: "github"`

            Supported Version Control System providers.

          - `org_name: string`

          - `metadata: optional map[string] or null`

          - `org_id: optional string or null`

      - `DisabledAdminRequestTypes object`

        Tracks changes to which admin request types are disabled.

        - `type: optional "disabled_admin_request_types"`

          default: disabled_admin_request_types

        - `current_value: optional array of string or null`

          Setting value immediately after this change

        - `previous_value: optional array of string or null`

          Setting value immediately before this change

      - `MemberUsageDashboardVisible object`

        The member usage dashboard visibility setting was changed for the organization.

        - `type: optional "member_usage_dashboard_visible"`

          default: member_usage_dashboard_visible

        - `current_value: optional boolean or null`

          Setting value immediately after this change

        - `previous_value: optional boolean or null`

          Setting value immediately before this change

      - `SmartReportsEnabled object`

        The setting that turns on Smart Reports (reports on how the organization uses Claude) was changed for the organization.

        - `type: optional "smart_reports_enabled"`

          default: smart_reports_enabled

        - `current_value: optional boolean or null`

          Setting value immediately after this change

        - `previous_value: optional boolean or null`

          Setting value immediately before this change. Null means the setting had not been set for the organization, so the plan default applied.

      - `MemberUsageRingEnabled object`

        The setting that shows members a usage ring in the message box was changed for the organization.

        - `type: optional "member_usage_ring_enabled"`

          default: member_usage_ring_enabled

        - `current_value: optional boolean or null`

          Setting value immediately after this change

        - `previous_value: optional boolean or null`

          Setting value immediately before this change. Null means the setting had not been set for the organization, which reads as off.

      - `BrowserCaptchaAttemptsEnabled object`

        The setting that lets members have Claude try to get through websites' CAPTCHAs and other human checks in its browsers was changed for the organization.

        - `type: optional "browser_captcha_attempts_enabled"`

          default: browser_captcha_attempts_enabled

        - `current_value: optional boolean or null`

          Setting value immediately after this change

        - `previous_value: optional boolean or null`

          Setting value immediately before this change. Null means the setting had not been set for the organization, so the default applied.

      - `BrowserSignInCodeLookupEnabled object`

        The setting that lets members have Claude find one-time sign-in codes and offer them for approval in its browsers was changed for the organization.

        - `type: optional "browser_sign_in_code_lookup_enabled"`

          default: browser_sign_in_code_lookup_enabled

        - `current_value: optional boolean or null`

          Setting value immediately after this change

        - `previous_value: optional boolean or null`

          Setting value immediately before this change. Null means the setting had not been set for the organization, so the default applied.

      - `CodeExecutionNetworkEgressEnabled object`

        The code execution network access setting was changed for the organization.

        - `type: optional "code_execution_network_egress_enabled"`

          default: code_execution_network_egress_enabled

        - `current_value: optional boolean or null`

          Setting value immediately after this change

        - `previous_value: optional boolean or null`

          Setting value immediately before this change

      - `CodeExecutionDomainAllowlistChanged object`

        The code execution domain allowlist setting was changed for the organization.

        - `type: optional "code_execution_domain_allowlist_changed"`

          default: code_execution_domain_allowlist_changed

        - `current_value: optional array of string or null`

          Setting value immediately after this change

        - `previous_value: optional array of string or null`

          Setting value immediately before this change

      - `CodeExecutionDomainAllowlistTemplateChanged object`

        The code execution domain allowlist template setting was changed for the organization.

        - `type: optional "code_execution_domain_allowlist_template_changed"`

          default: code_execution_domain_allowlist_template_changed

        - `current_value: optional "custom" or "full_egress" or "package_managers" or "unspecified" or null`

          Setting value immediately after this change

          - `"custom"`

          - `"full_egress"`

          - `"package_managers"`

          - `"unspecified"`

        - `previous_value: optional "custom" or "full_egress" or "package_managers" or "unspecified" or null`

          Setting value immediately before this change

          - `"custom"`

          - `"full_egress"`

          - `"package_managers"`

          - `"unspecified"`

      - `ChatEnabled object`

        The chat setting was changed for the organization.

        - `type: optional "chat_enabled"`

          default: chat_enabled

        - `current_value: optional boolean or null`

          Setting value immediately after this change

        - `previous_value: optional boolean or null`

          Setting value immediately before this change

      - `ClaudeCodeQuickWebSetupEnabled object`

        The Claude Code quick web setup setting was changed for the organization.

        - `type: optional "claude_code_quick_web_setup_enabled"`

          default: claude_code_quick_web_setup_enabled

        - `current_value: optional boolean or null`

          Setting value immediately after this change

        - `previous_value: optional boolean or null`

          Setting value immediately before this change

      - `ClaudeCodeTeamMemoryMode object`

        The Claude Code team memory mode setting was changed for the organization.

        - `type: optional "claude_code_team_memory_mode"`

          default: claude_code_team_memory_mode

        - `current_value: optional "all_org_members" or "github_repo" or "off" or 2 more or null`

          Setting value immediately after this change

          - `"all_org_members"`

          - `"github_repo"`

          - `"off"`

          - `"specific_groups"`

          - `"unspecified"`

        - `previous_value: optional "all_org_members" or "github_repo" or "off" or 2 more or null`

          Setting value immediately before this change

          - `"all_org_members"`

          - `"github_repo"`

          - `"off"`

          - `"specific_groups"`

          - `"unspecified"`

      - `BrowserExtensionSettings object`

        The browser extension setting was changed for the organization.

        - `type: optional "browser_extension_settings"`

          default: browser_extension_settings

        - `current_value: optional map[unknown] or null`

          Setting value immediately after this change

        - `previous_value: optional map[unknown] or null`

          Setting value immediately before this change

      - `IsDesktopExtensionAllowlistEnabled object`

        The desktop extension allowlist setting was changed for the organization.

        - `type: optional "is_desktop_extension_allowlist_enabled"`

          default: is_desktop_extension_allowlist_enabled

        - `current_value: optional boolean or null`

          Setting value immediately after this change

        - `previous_value: optional boolean or null`

          Setting value immediately before this change

      - `AllowMemberDataExport object`

        The per-member self-serve data export setting was changed for the organization.

        - `type: optional "allow_member_data_export"`

          default: allow_member_data_export

        - `current_value: optional boolean or null`

          Setting value immediately after this change

        - `previous_value: optional boolean or null`

          Setting value immediately before this change

      - `ClaudeAIDesignEnabled object`

        The Claude Design setting was changed for the organization.

        - `type: optional "claude_ai_design_enabled"`

          default: claude_ai_design_enabled

        - `current_value: optional boolean or null`

          Setting value immediately after this change

        - `previous_value: optional boolean or null`

          Setting value immediately before this change

      - `ClaudeScienceEnabled object`

        The setting that turns the standalone Claude Science desktop app on or off for the organization was changed.

        - `type: optional "claude_science_enabled"`

          default: claude_science_enabled

        - `current_value: optional boolean or null`

          Setting value immediately after this change

        - `previous_value: optional boolean or null`

          Setting value immediately before this change

      - `ClaudeScienceMemoryEnabled object`

        The memory setting for the standalone Claude Science desktop app was changed for the organization.

        - `type: optional "claude_science_memory_enabled"`

          default: claude_science_memory_enabled

        - `current_value: optional boolean or null`

          Setting value immediately after this change

        - `previous_value: optional boolean or null`

          Setting value immediately before this change

      - `ClaudeScienceCustomConnectorsEnabled object`

        The custom connectors setting for the standalone Claude Science desktop app was changed for the organization.

        - `type: optional "claude_science_custom_connectors_enabled"`

          default: claude_science_custom_connectors_enabled

        - `current_value: optional boolean or null`

          Setting value immediately after this change

        - `previous_value: optional boolean or null`

          Setting value immediately before this change

      - `ClaudeScienceCustomSkillsEnabled object`

        The custom skills setting for the standalone Claude Science desktop app was changed for the organization.

        - `type: optional "claude_science_custom_skills_enabled"`

          default: claude_science_custom_skills_enabled

        - `current_value: optional boolean or null`

          Setting value immediately after this change

        - `previous_value: optional boolean or null`

          Setting value immediately before this change

      - `ClaudeScienceManagedNetworkAllowlistEnabled object`

        The setting that puts the network allowlist for the standalone Claude Science desktop app under the organization's management, instead of each member managing their own, was changed for the organization.

        - `type: optional "claude_science_managed_network_allowlist_enabled"`

          default: claude_science_managed_network_allowlist_enabled

        - `current_value: optional boolean or null`

          Setting value immediately after this change

        - `previous_value: optional boolean or null`

          Setting value immediately before this change

      - `ClaudeScienceSSHHostsEnabled object`

        The Claude Science SSH hosts setting was changed for the organization.

        - `type: optional "claude_science_ssh_hosts_enabled"`

          default: claude_science_ssh_hosts_enabled

        - `current_value: optional boolean or null`

          Setting value immediately after this change

        - `previous_value: optional boolean or null`

          Setting value immediately before this change

      - `ClaudeScienceModalEnabled object`

        The setting that lets members connect Modal cloud compute in the standalone Claude Science desktop app was changed for the organization.

        - `type: optional "claude_science_modal_enabled"`

          default: claude_science_modal_enabled

        - `current_value: optional boolean or null`

          Setting value immediately after this change

        - `previous_value: optional boolean or null`

          Setting value immediately before this change

      - `ClaudeScienceScientificModelEndpointsEnabled object`

        The scientific model endpoints setting for the standalone Claude Science desktop app was changed for the organization.

        - `type: optional "claude_science_scientific_model_endpoints_enabled"`

          default: claude_science_scientific_model_endpoints_enabled

        - `current_value: optional boolean or null`

          Setting value immediately after this change

        - `previous_value: optional boolean or null`

          Setting value immediately before this change

      - `ClaudeScienceNetworkAllowlistChanged object`

        The hostnames on the organization's network allowlist for the standalone Claude Science desktop app were changed. The allowlist applies to members while the organization manages it.

        - `type: optional "claude_science_network_allowlist_changed"`

          default: claude_science_network_allowlist_changed

        - `current_value: optional array of string or null`

          Setting value immediately after this change: the organization's complete saved allowlist (built-in and custom domains alike) as lowercase hostnames, each optionally prefixed with '*.'. Null means no list is saved (this change reset it), so Claude Science's built-in allowlist applies; an empty list means a list with no domains on it is saved.

        - `previous_value: optional array of string or null`

          Setting value immediately before this change: the organization's complete saved allowlist (built-in and custom domains alike) as lowercase hostnames, each optionally prefixed with '*.'. Null means no list was saved at that point (never saved, or since reset), so Claude Science's built-in allowlist applied; an empty list means a list with no domains on it had been saved.

      - `ClaudeScienceModalWorkspaceAllowlistChanged object`

        The Modal cloud compute workspace allowlist setting for the standalone Claude Science desktop app was changed for the organization.

        - `type: optional "claude_science_modal_workspace_allowlist_changed"`

          default: claude_science_modal_workspace_allowlist_changed

        - `current_value: optional array of string or null`

          Setting value immediately after this change: the Modal workspace names members can connect to. Null or an empty list means any workspace is allowed.

        - `previous_value: optional array of string or null`

          Setting value immediately before this change: the Modal workspace names members could connect to. Null or an empty list means any workspace was allowed.

      - `ClaudeSciencePackageMirrorCondaChannelChanged object`

        The Claude Science package mirror setting for the conda channel was changed for the organization.

        - `type: optional "claude_science_package_mirror_conda_channel_changed"`

          default: claude_science_package_mirror_conda_channel_changed

        - `current_value: optional string or null`

          Setting value immediately after this change: the HTTPS URL of the organization's conda channel mirror, as saved (scheme, host, any non-default port, and path; the setting does not accept a username or password, a query string or a fragment in the URL). Null means none is set.

        - `previous_value: optional string or null`

          Setting value immediately before this change: the HTTPS URL of the organization's conda channel mirror, as saved (scheme, host, any non-default port, and path; the setting does not accept a username or password, a query string or a fragment in the URL). Null means none was set.

      - `ClaudeSciencePackageMirrorPipIndexChanged object`

        The Claude Science package mirror setting for the Python package index was changed for the organization.

        - `type: optional "claude_science_package_mirror_pip_index_changed"`

          default: claude_science_package_mirror_pip_index_changed

        - `current_value: optional string or null`

          Setting value immediately after this change: the HTTPS URL of the organization's Python (pip) package index mirror, as saved (scheme, host, any non-default port, and path; the setting does not accept a username or password, a query string or a fragment in the URL). Null means none is set.

        - `previous_value: optional string or null`

          Setting value immediately before this change: the HTTPS URL of the organization's Python (pip) package index mirror, as saved (scheme, host, any non-default port, and path; the setting does not accept a username or password, a query string or a fragment in the URL). Null means none was set.

      - `ClaudeAISkillPluginsScanningEnabled object`

        The skill and plugin security scanning setting was changed for the organization.

        - `type: optional "claude_ai_skill_plugins_scanning_enabled"`

          default: claude_ai_skill_plugins_scanning_enabled

        - `current_value: optional boolean or null`

          Setting value immediately after this change

        - `previous_value: optional boolean or null`

          Setting value immediately before this change

      - `ArtifactPublishingEnabled object`

        The Artifact publishing setting was changed for the organization.

        - `type: optional "artifact_publishing_enabled"`

          default: artifact_publishing_enabled

        - `current_value: optional boolean or null`

          Setting value immediately after this change

        - `previous_value: optional boolean or null`

          Setting value immediately before this change

      - `ArtifactExternalSharingEnabled object`

        The Artifact external sharing setting was changed for the organization.

        - `type: optional "artifact_external_sharing_enabled"`

          default: artifact_external_sharing_enabled

        - `current_value: optional boolean or null`

          Setting value immediately after this change

        - `previous_value: optional boolean or null`

          Setting value immediately before this change

      - `ArtifactPresenceEnabled object`

        The Artifact presence setting was changed for the organization.

        - `type: optional "artifact_presence_enabled"`

          default: artifact_presence_enabled

        - `current_value: optional boolean or null`

          Setting value immediately after this change

        - `previous_value: optional boolean or null`

          Setting value immediately before this change

      - `ClaudeAISkillSharingEnabled object`

        The Claude.ai skill sharing setting was changed for the organization.

        - `type: optional "claude_ai_skill_sharing_enabled"`

          default: claude_ai_skill_sharing_enabled

        - `current_value: optional boolean or null`

          Setting value immediately after this change

        - `previous_value: optional boolean or null`

          Setting value immediately before this change

      - `ClaudeAISkillSharingOrgEnabled object`

        The Claude.ai organization-wide skill sharing setting was changed for the organization.

        - `type: optional "claude_ai_skill_sharing_org_enabled"`

          default: claude_ai_skill_sharing_org_enabled

        - `current_value: optional boolean or null`

          Setting value immediately after this change

        - `previous_value: optional boolean or null`

          Setting value immediately before this change

      - `ClaudeAISkillSharingGroupEnabled object`

        The Claude.ai group-based skill sharing setting was changed for the organization.

        - `type: optional "claude_ai_skill_sharing_group_enabled"`

          default: claude_ai_skill_sharing_group_enabled

        - `current_value: optional boolean or null`

          Setting value immediately after this change

        - `previous_value: optional boolean or null`

          Setting value immediately before this change

      - `ClaudeAISkillPublishPolicy object`

        The Claude.ai organization skill publish policy was changed for the organization.

        - `type: optional "claude_ai_skill_publish_policy"`

          default: claude_ai_skill_publish_policy

        - `current_value: optional "off" or "open" or "review" or "unspecified" or null`

          Setting value immediately after this change

          - `"off"`

          - `"open"`

          - `"review"`

          - `"unspecified"`

        - `previous_value: optional "off" or "open" or "review" or "unspecified" or null`

          Setting value immediately before this change

          - `"off"`

          - `"open"`

          - `"review"`

          - `"unspecified"`

      - `ClaudeCodeRemoteControlEnabled object`

        The Claude Code remote control setting was changed for the organization.

        - `type: optional "claude_code_remote_control_enabled"`

          default: claude_code_remote_control_enabled

        - `current_value: optional boolean or null`

          Setting value immediately after this change

        - `previous_value: optional boolean or null`

          Setting value immediately before this change

      - `ClaudeCodeRemoteControlDefaultEnabled object`

        The Claude Code remote control auto-enable default was changed for the organization.

        - `type: optional "claude_code_remote_control_default_enabled"`

          default: claude_code_remote_control_default_enabled

        - `current_value: optional boolean or null`

          Setting value immediately after this change

        - `previous_value: optional boolean or null`

          Setting value immediately before this change

      - `ClaudeCodeRoutinesEnabled object`

        The Claude Code routines setting was changed for the organization.

        - `type: optional "claude_code_routines_enabled"`

          default: claude_code_routines_enabled

        - `current_value: optional boolean or null`

          Setting value immediately after this change

        - `previous_value: optional boolean or null`

          Setting value immediately before this change

      - `ClaudeCodeWorkflowsEnabled object`

        The Claude Code Workflows setting was changed for the organization.

        - `type: optional "claude_code_workflows_enabled"`

          default: claude_code_workflows_enabled

        - `current_value: optional boolean or null`

          Setting value immediately after this change

        - `previous_value: optional boolean or null`

          Setting value immediately before this change

      - `FrontierServicesDataUseEnabled object`

        The frontier services data use setting was changed for the organization.

        - `type: optional "frontier_services_data_use_enabled"`

          default: frontier_services_data_use_enabled

        - `current_value: optional boolean or null`

          Setting value immediately after this change

        - `previous_value: optional boolean or null`

          Setting value immediately before this change

      - `LtiCourseProjectsEnabled object`

        The LTI course projects setting was changed for the organization.

        - `type: optional "lti_course_projects_enabled"`

          default: lti_course_projects_enabled

        - `current_value: optional boolean or null`

          Setting value immediately after this change

        - `previous_value: optional boolean or null`

          Setting value immediately before this change

      - `ClaudeAISkillCreationEnabled object`

        The Claude.ai skill creation setting was changed for the organization.

        - `type: optional "claude_ai_skill_creation_enabled"`

          default: claude_ai_skill_creation_enabled

        - `current_value: optional boolean or null`

          Setting value immediately after this change

        - `previous_value: optional boolean or null`

          Setting value immediately before this change

      - `ClaudeCodeGitHubAnalyticsEnabled object`

        The Claude Code GitHub analytics setting was changed for the organization.

        - `type: optional "claude_code_github_analytics_enabled"`

          default: claude_code_github_analytics_enabled

        - `current_value: optional boolean or null`

          Setting value immediately after this change

        - `previous_value: optional boolean or null`

          Setting value immediately before this change

      - `ClaudeCodeHideManagedEnvironments object`

        The Claude Code hide managed environments setting was changed for the organization.

        - `type: optional "claude_code_hide_managed_environments"`

          default: claude_code_hide_managed_environments

        - `current_value: optional boolean or null`

          Setting value immediately after this change

        - `previous_value: optional boolean or null`

          Setting value immediately before this change

      - `ClaudeCodeAllowSessionPoolMoves object`

        The Claude Code allow session pool moves setting was changed for the organization.

        - `type: optional "claude_code_allow_session_pool_moves"`

          default: claude_code_allow_session_pool_moves

        - `current_value: optional boolean or null`

          Setting value immediately after this change

        - `previous_value: optional boolean or null`

          Setting value immediately before this change

      - `ClaudeCodeDisableAnthropicCompute object`

        The Claude Code disable Anthropic compute setting was changed for the organization.

        - `type: optional "claude_code_disable_anthropic_compute"`

          default: claude_code_disable_anthropic_compute

        - `current_value: optional boolean or null`

          Setting value immediately after this change

        - `previous_value: optional boolean or null`

          Setting value immediately before this change

      - `ClaudeCodeMetricsLoggingEnabled object`

        The Claude Code metrics logging setting was changed for the organization.

        - `type: optional "claude_code_metrics_logging_enabled"`

          default: claude_code_metrics_logging_enabled

        - `current_value: optional boolean or null`

          Setting value immediately after this change

        - `previous_value: optional boolean or null`

          Setting value immediately before this change

      - `ClaudeCodeFastModeEnabled object`

        The Claude Code fast mode setting was changed for the organization.

        - `type: optional "claude_code_fast_mode_enabled"`

          default: claude_code_fast_mode_enabled

        - `current_value: optional boolean or null`

          Setting value immediately after this change

        - `previous_value: optional boolean or null`

          Setting value immediately before this change

      - `ClaudeCodeTrustedDevicesRequired object`

        The Claude Code trusted devices setting was changed for the organization.

        - `type: optional "claude_code_trusted_devices_required"`

          default: claude_code_trusted_devices_required

        - `current_value: optional boolean or null`

          Setting value immediately after this change

        - `previous_value: optional boolean or null`

          Setting value immediately before this change

      - `CoworkTrustedDevicesRequired object`

        The Cowork trusted devices enforcement setting was changed for the organization.

        - `type: optional "cowork_trusted_devices_required"`

          default: cowork_trusted_devices_required

        - `current_value: optional boolean or null`

          Setting value immediately after this change

        - `previous_value: optional boolean or null`

          Setting value immediately before this change

      - `InlineVisualizationsEnabled object`

        The inline visualizations setting was changed for the organization.

        - `type: optional "inline_visualizations_enabled"`

          default: inline_visualizations_enabled

        - `current_value: optional boolean or null`

          Setting value immediately after this change

        - `previous_value: optional boolean or null`

          Setting value immediately before this change

      - `OrganizationBannerSettings object`

        The organization banner setting was changed.

        - `type: optional "organization_banner_settings"`

          default: organization_banner_settings

        - `current_value: optional map[unknown] or null`

          Setting value immediately after this change

        - `previous_value: optional map[unknown] or null`

          Setting value immediately before this change

      - `ClaudeInSlackSettings object`

        The Claude in Slack setting was changed for the organization.

        - `type: optional "claude_in_slack_settings"`

          default: claude_in_slack_settings

        - `current_value: optional map[unknown] or null`

          Setting value immediately after this change

        - `previous_value: optional map[unknown] or null`

          Setting value immediately before this change

      - `ClaudeCodeDefaultWorkerEnvironmentID object`

        The Claude Code default worker environment setting was changed for the organization.

        - `type: optional "claude_code_default_worker_environment_id"`

          default: claude_code_default_worker_environment_id

        - `current_value: optional string or null`

          Setting value immediately after this change

        - `previous_value: optional string or null`

          Setting value immediately before this change

      - `ClaudeCodeDefaultWorkerPoolID object`

        The Claude Code default worker pool setting was changed for the organization.

        - `type: optional "claude_code_default_worker_pool_id"`

          default: claude_code_default_worker_pool_id

        - `current_value: optional string or null`

          Setting value immediately after this change

        - `previous_value: optional string or null`

          Setting value immediately before this change

      - `ManagedAgentsEnabled object`

        The managed agents setting was changed for the organization.

        - `type: optional "managed_agents_enabled"`

          default: managed_agents_enabled

        - `current_value: optional boolean or null`

          Setting value immediately after this change

        - `previous_value: optional boolean or null`

          Setting value immediately before this change

      - `ClaudeScienceFeaturedConnectorsDefaultChanged object`

        The organization-wide default for featured connectors in the standalone Claude Science desktop app was changed for the organization.

        - `type: optional "claude_science_featured_connectors_default_changed"`

          default: claude_science_featured_connectors_default_changed

        - `current_value: optional boolean or null`

          Setting value immediately after this change: whether featured connectors not set individually are on for members. Null means no organization-wide default is set (this change removed it), so the plan default applies.

        - `previous_value: optional boolean or null`

          Setting value immediately before this change: whether featured connectors not set individually were on for members. Null means no organization-wide default was set, so the plan default applied.

      - `ClaudeScienceFeaturedConnectorsEnabledListChanged object`

        The list of featured connectors individually turned on for members in the standalone Claude Science desktop app was changed for the organization.

        - `type: optional "claude_science_featured_connectors_enabled_list_changed"`

          default: claude_science_featured_connectors_enabled_list_changed

        - `current_value: optional array of string or null`

          Setting value immediately after this change: the ids of the featured connectors individually turned on. Null or an empty list means none.

        - `previous_value: optional array of string or null`

          Setting value immediately before this change: the ids of the featured connectors individually turned on. Null or an empty list means none.

      - `ClaudeScienceFeaturedConnectorsDisabledListChanged object`

        The list of featured connectors individually turned off for members in the standalone Claude Science desktop app was changed for the organization.

        - `type: optional "claude_science_featured_connectors_disabled_list_changed"`

          default: claude_science_featured_connectors_disabled_list_changed

        - `current_value: optional array of string or null`

          Setting value immediately after this change: the ids of the featured connectors individually turned off. Null or an empty list means none.

        - `previous_value: optional array of string or null`

          Setting value immediately before this change: the ids of the featured connectors individually turned off. Null or an empty list means none.

      - `ClaudeScienceFeaturedSkillsDefaultChanged object`

        The organization-wide default for featured skills in the standalone Claude Science desktop app was changed for the organization.

        - `type: optional "claude_science_featured_skills_default_changed"`

          default: claude_science_featured_skills_default_changed

        - `current_value: optional boolean or null`

          Setting value immediately after this change: whether featured skills not set individually are on for members. Null means no organization-wide default is set (this change removed it), so the plan default applies.

        - `previous_value: optional boolean or null`

          Setting value immediately before this change: whether featured skills not set individually were on for members. Null means no organization-wide default was set, so the plan default applied.

      - `ClaudeScienceFeaturedSkillsEnabledListChanged object`

        The list of featured skills individually turned on for members in the standalone Claude Science desktop app was changed for the organization.

        - `type: optional "claude_science_featured_skills_enabled_list_changed"`

          default: claude_science_featured_skills_enabled_list_changed

        - `current_value: optional array of string or null`

          Setting value immediately after this change: the ids of the featured skills individually turned on. Null or an empty list means none.

        - `previous_value: optional array of string or null`

          Setting value immediately before this change: the ids of the featured skills individually turned on. Null or an empty list means none.

      - `ClaudeScienceFeaturedSkillsDisabledListChanged object`

        The list of featured skills individually turned off for members in the standalone Claude Science desktop app was changed for the organization.

        - `type: optional "claude_science_featured_skills_disabled_list_changed"`

          default: claude_science_featured_skills_disabled_list_changed

        - `current_value: optional array of string or null`

          Setting value immediately after this change: the ids of the featured skills individually turned off. Null or an empty list means none.

        - `previous_value: optional array of string or null`

          Setting value immediately before this change: the ids of the featured skills individually turned off. Null or an empty list means none.

      - `FilesAPIEnabled object`

        The Files API was turned on or off for the organization.

        - `type: optional "files_api_enabled"`

          default: files_api_enabled

        - `current_value: optional boolean or null`

          Setting value immediately after this change

        - `previous_value: optional boolean or null`

          Setting value immediately before this change

      - `SkillsAPIEnabled object`

        The Skills API was turned on or off for the organization.

        - `type: optional "skills_api_enabled"`

          default: skills_api_enabled

        - `current_value: optional boolean or null`

          Setting value immediately after this change

        - `previous_value: optional boolean or null`

          Setting value immediately before this change

      - `PasswordManagerIntegrationEnabled object`

        The password manager integration setting was changed for the organization.

        - `type: optional "password_manager_integration_enabled"`

          default: password_manager_integration_enabled

        - `current_value: optional boolean or null`

          Setting value immediately after this change

        - `previous_value: optional boolean or null`

          Setting value immediately before this change

      - `APIKeyCreationEnabled object`

        The setting that allows members to create new API keys was changed for the organization.

        - `type: optional "api_key_creation_enabled"`

          default: api_key_creation_enabled

        - `current_value: optional boolean or null`

          Setting value immediately after this change

        - `previous_value: optional boolean or null`

          Setting value immediately before this change

      - `KeylessSignInEnabled object`

        The setting that allows members to use the API without an API key, by signing in to an app, was changed for the organization.

        - `type: optional "keyless_sign_in_enabled"`

          default: keyless_sign_in_enabled

        - `current_value: optional boolean or null`

          Setting value immediately after this change

        - `previous_value: optional boolean or null`

          Setting value immediately before this change. Null means the setting had not been set for the organization, so it was on.

      - `ClaudeAcademyInferenceEnabled object`

        The setting that lets members use Claude in Claude Academy was changed for the organization.

        - `type: optional "claude_academy_inference_enabled"`

          default: claude_academy_inference_enabled

        - `current_value: optional boolean or null`

          Setting value immediately after this change

        - `previous_value: optional boolean or null`

          Setting value immediately before this change

      - `ClaudeScienceLocalWorkImportEnabled object`

        The Claude Science setting that lets members access projects, sessions, and artifacts previously saved on their computer under other sign-ins, and add them to their account in the organization, was changed for the organization.

        - `type: optional "claude_science_local_work_import_enabled"`

          default: claude_science_local_work_import_enabled

        - `current_value: optional boolean or null`

          Setting value immediately after this change

        - `previous_value: optional boolean or null`

          Setting value immediately before this change

      - `ClaudeAIProjectSharingEnabled object`

        The Claude.ai project sharing setting (whether members can share projects with new recipients: people, groups, or the whole organization) was changed for the organization.

        - `type: optional "claude_ai_project_sharing_enabled"`

          default: claude_ai_project_sharing_enabled

        - `current_value: optional boolean or null`

          Setting value immediately after this change

        - `previous_value: optional boolean or null`

          Setting value immediately before this change

      - `EmailUpdatesFromAnthropicEnabled object`

        The "Email updates from Anthropic" setting was changed for the organization.

        - `type: optional "email_updates_from_anthropic_enabled"`

          default: email_updates_from_anthropic_enabled

        - `current_value: optional boolean or null`

          Setting value immediately after this change

        - `previous_value: optional boolean or null`

          Setting value immediately before this change. Null means the setting had not been set for the organization, so the default (on) applied.

      - `ClaudeSecurityOverlappingProjectsEnabled object`

        The Claude Security "Overlapping projects" setting (whether more than one project may cover the same code) was changed for the organization.

        - `type: optional "claude_security_overlapping_projects_enabled"`

          default: claude_security_overlapping_projects_enabled

        - `current_value: optional boolean or null`

          Setting value immediately after this change. Null means the setting is not set for the organization, so the default (off) applies.

        - `previous_value: optional boolean or null`

          Setting value immediately before this change. Null means the setting had not been set for the organization, so the default (off) applied.

      - `ArtifactTypeSlidesEnabled object`

        The setting that lets members create Slides, one of Anthropic's built-in Artifact types, was changed for the organization.

        - `type: optional "artifact_type_slides_enabled"`

          default: artifact_type_slides_enabled

        - `current_value: optional boolean or null`

          Setting value immediately after this change

        - `previous_value: optional boolean or null`

          Setting value immediately before this change. Null means the setting had not been set for the organization, so the plan default applied.

      - `ArtifactTypeDesignEnabled object`

        The setting that lets members create Design, one of Anthropic's built-in Artifact types and separate from the Claude Design setting, was changed for the organization.

        - `type: optional "artifact_type_design_enabled"`

          default: artifact_type_design_enabled

        - `current_value: optional boolean or null`

          Setting value immediately after this change

        - `previous_value: optional boolean or null`

          Setting value immediately before this change. Null means the setting had not been set for the organization, so the plan default applied.

      - `ArtifactTypeDesignSystemsEnabled object`

        The setting that lets members create Design systems, one of Anthropic's built-in Artifact types, was changed for the organization.

        - `type: optional "artifact_type_design_systems_enabled"`

          default: artifact_type_design_systems_enabled

        - `current_value: optional boolean or null`

          Setting value immediately after this change

        - `previous_value: optional boolean or null`

          Setting value immediately before this change. Null means the setting had not been set for the organization, so the plan default applied.

      - `ArtifactTypeDocsEnabled object`

        The setting that lets members create Claude Docs, one of Anthropic's built-in Artifact types, was changed for the organization.

        - `type: optional "artifact_type_docs_enabled"`

          default: artifact_type_docs_enabled

        - `current_value: optional boolean or null`

          Setting value immediately after this change

        - `previous_value: optional boolean or null`

          Setting value immediately before this change. Null means the setting had not been set for the organization, so the plan default applied.

      - `ClaudeSecurityCreateProjectsEnabled object`

        The Claude Security "Create projects" setting (whether members may create Claude Security projects) was changed for the organization.

        - `type: optional "claude_security_create_projects_enabled"`

          default: claude_security_create_projects_enabled

        - `current_value: optional boolean or null`

          Setting value immediately after this change. Null means the setting is not set, so its default applies.

        - `previous_value: optional boolean or null`

          Setting value immediately before this change. Null means the setting was not set, so its default applied.

      - `ClaudeSecurityViewAllProjectsEnabled object`

        The Claude Security "View all projects" setting (whether members may open every project in their workspace, including archived projects and projects not shared with them) was changed for the organization.

        - `type: optional "claude_security_view_all_projects_enabled"`

          default: claude_security_view_all_projects_enabled

        - `current_value: optional boolean or null`

          Setting value immediately after this change. Null means the setting is not set, so its default applies.

        - `previous_value: optional boolean or null`

          Setting value immediately before this change. Null means the setting was not set, so its default applied.

      - `ClaudeSecurityTriageAllProjectsEnabled object`

        The Claude Security "Triage all projects" setting (whether members who have "View all projects" may also triage findings in every project in their workspace, except archived projects) was changed for the organization.

        - `type: optional "claude_security_triage_all_projects_enabled"`

          default: claude_security_triage_all_projects_enabled

        - `current_value: optional boolean or null`

          Setting value immediately after this change. Null means the setting is not set, so its default applies.

        - `previous_value: optional boolean or null`

          Setting value immediately before this change. Null means the setting was not set, so its default applied.

      - `ArtifactTypeMotionEnabled object`

        The setting that lets members create Motion, one of Anthropic's built-in Artifact types, was changed for the organization.

        - `type: optional "artifact_type_motion_enabled"`

          default: artifact_type_motion_enabled

        - `current_value: optional boolean or null`

          Setting value immediately after this change

        - `previous_value: optional boolean or null`

          Setting value immediately before this change. Null means the setting had not been set for the organization, so the plan default applied.

      - `ClaudeAIChatOrgSharingEnabled object`

        The Claude.ai setting that lets members share a chat with everyone in the organization was changed for the organization.

        - `type: optional "claude_ai_chat_org_sharing_enabled"`

          default: claude_ai_chat_org_sharing_enabled

        - `current_value: optional boolean or null`

          Setting value immediately after this change

        - `previous_value: optional boolean or null`

          Setting value immediately before this change. Null means the setting had not been set for the organization, so the default (on) applied.

      - `ArtifactTypeDashboardsEnabled object`

        The setting that lets members create Dashboards, one of Anthropic's built-in Artifact types, was changed for the organization.

        - `type: optional "artifact_type_dashboards_enabled"`

          default: artifact_type_dashboards_enabled

        - `current_value: optional boolean or null`

          Setting value immediately after this change

        - `previous_value: optional boolean or null`

          Setting value immediately before this change. Null means the setting had not been set for the organization, so the plan default applied.

      - `BuiltInBrowserDataImportEnabled object`

        The setting that lets members import cookies and site data from other browsers into the Claude desktop app's built-in browser was changed for the organization.

        - `type: optional "built_in_browser_data_import_enabled"`

          default: built_in_browser_data_import_enabled

        - `current_value: optional boolean or null`

          Setting value immediately after this change

        - `previous_value: optional boolean or null`

          Setting value immediately before this change. Null means the setting was not set, so its default applied.

      - `ArtifactParentOrganizationInvitesEnabled object`

        The setting that allows email invitations to an artifact for people in other organizations under the same parent organization was changed for the organization.

        - `type: optional "artifact_parent_organization_invites_enabled"`

          default: artifact_parent_organization_invites_enabled

        - `current_value: optional boolean or null`

          Setting value immediately after this change

        - `previous_value: optional boolean or null`

          Setting value immediately before this change. Null means the setting had not been set for the organization, so it was off.

      - `ClaudeScienceAutoModeEnabled object`

        The setting that lets members use auto mode in the standalone Claude Science desktop app was changed for the organization. In auto mode, Claude approves its own actions instead of asking the member to approve each one.

        - `type: optional "claude_science_auto_mode_enabled"`

          default: claude_science_auto_mode_enabled

        - `current_value: optional boolean or null`

          Setting value immediately after this change

        - `previous_value: optional boolean or null`

          Setting value immediately before this change

      - `ConnectorRequestsOptedIn object`

        The organization's opt-in to connector requests, which lets members ask the organization's owners to add a connector, was changed. The "Let members request connectors" switch sets it the first time it is turned on; turning that switch off, or on again, is recorded as a `disabled_admin_request_types` change (`enable_connector` joins or leaves the list).

        - `type: optional "connector_requests_opted_in"`

          default: connector_requests_opted_in

        - `current_value: optional boolean or null`

          Setting value immediately after this change

        - `previous_value: optional boolean or null`

          Setting value immediately before this change. Null means the organization had never opted in or out.

      - `ProductFeedbackEnabled object`

        The setting that lets members share product feedback with Anthropic was changed for the organization.

        - `type: optional "product_feedback_enabled"`

          default: product_feedback_enabled

        - `current_value: optional boolean or null`

          Setting value immediately after this change

        - `previous_value: optional boolean or null`

          Setting value immediately before this change. Null means the setting had not been set for the organization.

      - `ClaudeSecurityManageAllProjectsEnabled object`

        The Claude Security "Manage all projects" setting (whether members who have "Triage all projects" may also manage every project in their workspace, including archived projects and projects not shared with them, and change any project's owner) was changed for the organization.

        - `type: optional "claude_security_manage_all_projects_enabled"`

          default: claude_security_manage_all_projects_enabled

        - `current_value: optional boolean or null`

          Setting value immediately after this change. Null means the setting is not set, so its default applies.

        - `previous_value: optional boolean or null`

          Setting value immediately before this change. Null means the setting was not set, so its default applied.

      - `ArtifactOrganizationWideSharingEnabled object`

        The artifact organization-wide sharing setting was changed for the organization.

        - `type: optional "artifact_organization_wide_sharing_enabled"`

          default: artifact_organization_wide_sharing_enabled

        - `current_value: optional boolean or null`

          Setting value immediately after this change

        - `previous_value: optional boolean or null`

          Setting value immediately before this change. Null means the setting had not been set for the organization, so the plan default applied.

      - `ArtifactOutsideOrganizationInvitesEnabled object`

        The setting that allows email invitations to an artifact for people outside the organization was changed for the organization.

        - `type: optional "artifact_outside_organization_invites_enabled"`

          default: artifact_outside_organization_invites_enabled

        - `current_value: optional boolean or null`

          Setting value immediately after this change

        - `previous_value: optional boolean or null`

          Setting value immediately before this change. Null means the setting had not been set for the organization, so the plan default applied.

      - `ClaudeDuetProactiveUsageCreditsEnabled object`

        The setting that lets Claude Duet's scheduled morning briefs and check-ins use usage credits when a member is at a usage limit was changed.

        - `type: optional "claude_duet_proactive_usage_credits_enabled"`

          default: claude_duet_proactive_usage_credits_enabled

        - `current_value: optional boolean or null`

          Setting value immediately after this change

        - `previous_value: optional boolean or null`

          Setting value immediately before this change. Null means the setting had not been set for the organization, so the organization's default applied.

      - `ArtifactPublicBrowsingEnabled object`

        The setting that lets members browse public artifacts and their creators in Explore was changed for the organization.

        - `type: optional "artifact_public_browsing_enabled"`

          default: artifact_public_browsing_enabled

        - `current_value: optional boolean or null`

          Setting value immediately after this change

        - `previous_value: optional boolean or null`

          Setting value immediately before this change. Null means the setting had not been set for the organization, so the plan default applied.

      - `ArtifactSharedBrowsingEnabled object`

        The setting that lets members browse a list of the artifacts shared across the organization was changed for the organization.

        - `type: optional "artifact_shared_browsing_enabled"`

          default: artifact_shared_browsing_enabled

        - `current_value: optional boolean or null`

          Setting value immediately after this change

        - `previous_value: optional boolean or null`

          Setting value immediately before this change. Null means the setting had not been set for the organization, so the plan default applied.

      - `ArtifactListedByDefaultEnabled object`

        The setting that lists artifacts shared across the organization by default was changed for the organization.

        - `type: optional "artifact_listed_by_default_enabled"`

          default: artifact_listed_by_default_enabled

        - `current_value: optional boolean or null`

          Setting value immediately after this change

        - `previous_value: optional boolean or null`

          Setting value immediately before this change. Null means the setting had not been set for the organization, so the plan default applied.

      - `ArtifactBadgesEnabled object`

        The Achievements setting, which shows members achievements and rankings for the artifacts shared across the organization, was changed for the organization.

        - `type: optional "artifact_badges_enabled"`

          default: artifact_badges_enabled

        - `current_value: optional boolean or null`

          Setting value immediately after this change

        - `previous_value: optional boolean or null`

          Setting value immediately before this change. Null means the setting had not been set for the organization, so the plan default applied.

      - `ArtifactListedByDefaultSince object`

        The time from which artifacts shared across the organization are listed by default was changed for the organization.

        - `type: optional "artifact_listed_by_default_since"`

          default: artifact_listed_by_default_since

        - `current_value: optional string or null`

          The time immediately after this change. Artifacts created before it are not listed by default, and 1970-01-01T00:00:00Z covers all of them.

          format: date-time

        - `previous_value: optional string or null`

          The time immediately before this change. Null means none had been set.

          format: date-time

      - `ArtifactPersonalizedRecommendationsEnabled object`

        The setting that recommends artifacts shared across the organization to each member was changed for the organization.

        - `type: optional "artifact_personalized_recommendations_enabled"`

          default: artifact_personalized_recommendations_enabled

        - `current_value: optional boolean or null`

          Setting value immediately after this change

        - `previous_value: optional boolean or null`

          Setting value immediately before this change. Null means the setting had not been set for the organization, so the plan default applied.

      - `ClaudeDesktopAutoUpdatesDisabled object`

        The Claude Desktop "Auto-updates" setting (whether the app downloads and installs new versions on its own) was changed for the organization.

        - `type: optional "claude_desktop_auto_updates_disabled"`

          default: claude_desktop_auto_updates_disabled

        - `current_value: optional boolean or null`

          Setting value immediately after this change: true means "Auto-updates" is off; false or null means it is on.

        - `previous_value: optional boolean or null`

          Setting value immediately before this change: true means "Auto-updates" was off; false or null means it was on.

      - `ClaudeDesktopLocalMcpServersDisabled object`

        The Claude Desktop "Allow local MCP servers" setting (whether members may add MCP servers that run on their computer) was changed for the organization.

        - `type: optional "claude_desktop_local_mcp_servers_disabled"`

          default: claude_desktop_local_mcp_servers_disabled

        - `current_value: optional boolean or null`

          Setting value immediately after this change: true means "Allow local MCP servers" is off; false or null means it is on.

        - `previous_value: optional boolean or null`

          Setting value immediately before this change: true means "Allow local MCP servers" was off; false or null means it was on.

      - `ClaudeDesktopExtensionsBlocked object`

        The Claude Desktop option "Block all desktop extensions" (which blocks every desktop extension, even those on the organization's desktop extension allowlist) was chosen or cleared for the organization.

        - `type: optional "claude_desktop_extensions_blocked"`

          default: claude_desktop_extensions_blocked

        - `current_value: optional boolean or null`

          Setting value immediately after this change: true means "Block all desktop extensions" is chosen; false or null means it is not.

        - `previous_value: optional boolean or null`

          Setting value immediately before this change: true means "Block all desktop extensions" was chosen; false or null means it was not.

      - `ClaudeDesktopExtensionDirectoryHidden object`

        The setting that hides the extension directory in members' Claude Desktop apps was changed for the organization, either by the "Block all desktop extensions" option, which also hides the directory, or by the "Show extension directory" switch.

        - `type: optional "claude_desktop_extension_directory_hidden"`

          default: claude_desktop_extension_directory_hidden

        - `current_value: optional boolean or null`

          Setting value immediately after this change: true means this setting hides the extension directory; false or null means it does not.

        - `previous_value: optional boolean or null`

          Setting value immediately before this change: true means this setting hid the extension directory; false or null means it did not.

      - `ClaudeDesktopWorkspaceFoldersDisabled object`

        The Claude Desktop "Allow workspace folders" setting (whether members may open folders on their computer in the app) was changed for the organization.

        - `type: optional "claude_desktop_workspace_folders_disabled"`

          default: claude_desktop_workspace_folders_disabled

        - `current_value: optional boolean or null`

          Setting value immediately after this change: true means "Allow workspace folders" is off; false or null means it is on.

        - `previous_value: optional boolean or null`

          Setting value immediately before this change: true means "Allow workspace folders" was off; false or null means it was on.

      - `ClaudeDesktopWorkspaceFoldersLimited object`

        The Claude Desktop choice between "Allow all folders" and "Allow only the folders on the list", under "Allow workspace folders", was changed for the organization.

        - `type: optional "claude_desktop_workspace_folders_limited"`

          default: claude_desktop_workspace_folders_limited

        - `current_value: optional boolean or null`

          Setting value immediately after this change: true means "Allow only the folders on the list" is chosen; false or null means "Allow all folders" is. Neither applies while "Allow workspace folders" is off.

        - `previous_value: optional boolean or null`

          Setting value immediately before this change: true means "Allow only the folders on the list" was chosen; false or null means "Allow all folders" was. Neither applied while "Allow workspace folders" was off.

      - `ClaudeDesktopAllowedFoldersChanged object`

        The Claude Desktop folder lists for "Allow only the folders on the list" were changed for the organization. The folder counts can stay the same, for example when one folder replaces another or a folder is made read-only.

        - `type: optional "claude_desktop_allowed_folders_changed"`

          default: claude_desktop_allowed_folders_changed

        - `current_value: optional object or null`

          The lists immediately after this change. Always set.

          - `mac_and_linux_all_folders: optional boolean or null`

            True means "All folders" is chosen for Mac and Linux, so that list limits nothing; false means the list applies. Always set.

          - `mac_and_linux_folder_count: optional number or null`

            Number of folders on the Mac and Linux list; 0 means "No folders" is chosen. Null or absent exactly when mac_and_linux_all_folders is true.

          - `windows_all_folders: optional boolean or null`

            True means "All folders" is chosen for Windows, so that list limits nothing; false means the list applies. Always set.

          - `windows_folder_count: optional number or null`

            Number of folders on the Windows list; 0 means "No folders" is chosen. Null or absent exactly when windows_all_folders is true.

        - `previous_value: optional object or null`

          The lists immediately before this change. Null if no lists were saved before, if the earlier lists could not be read, or if another save of the lists happened at the same time. In the last two cases, the entry may record no real change.

          - `mac_and_linux_all_folders: optional boolean or null`

            True means "All folders" is chosen for Mac and Linux, so that list limits nothing; false means the list applies. Always set.

          - `mac_and_linux_folder_count: optional number or null`

            Number of folders on the Mac and Linux list; 0 means "No folders" is chosen. Null or absent exactly when mac_and_linux_all_folders is true.

          - `windows_all_folders: optional boolean or null`

            True means "All folders" is chosen for Windows, so that list limits nothing; false means the list applies. Always set.

          - `windows_folder_count: optional number or null`

            Number of folders on the Windows list; 0 means "No folders" is chosen. Null or absent exactly when windows_all_folders is true.

      - `ClaudeDesktopOrganizationRequired object`

        The "Require this organization in Claude Desktop" setting (whether members who also belong to another organization must switch to this one in Claude Desktop) was changed for the organization.

        - `type: optional "claude_desktop_organization_required"`

          default: claude_desktop_organization_required

        - `current_value: optional boolean or null`

          Setting value immediately after this change. Null means the setting is no longer set for the organization, so it is off.

        - `previous_value: optional boolean or null`

          Setting value immediately before this change. Null means the setting had not been set for the organization, so it was off.

      - `ClaudeComputerUseEnabled object`

        The "Computer use" setting (whether members whose role allows it may let Claude see the screen and use the mouse and keyboard of their own computer) was changed for the organization.

        - `type: optional "claude_computer_use_enabled"`

          default: claude_computer_use_enabled

        - `current_value: optional boolean or null`

          Setting value immediately after this change. Always set.

        - `previous_value: optional boolean or null`

          Setting value immediately before this change. Null means the setting had not been set for the organization, so the plan default applied.

      - `ClaudeComputerUseDeniedAppsChanged object`

        The organization's list of denied apps for computer use (while in use, the apps on members' computers that Claude cannot ask to use) was changed. The entry gives only the number of app IDs (one app can have several), never the IDs or what was added or removed: the number can stay the same.

        - `type: optional "claude_computer_use_denied_apps_changed"`

          default: claude_computer_use_denied_apps_changed

        - `current_value: optional number or null`

          Number of app IDs on the list immediately after this change. 0 means the list was cleared. Always set.

        - `previous_value: optional number or null`

          Number of app IDs on the list immediately before this change. 0 means the organization had no list. Null means the stored list could not be read.

      - `ClaudeComputerUseAllowedAppsChanged object`

        The organization's list of allowed apps for computer use (while in use, the only apps on members' computers that Claude can ask to use) was changed. The entry gives only the number of app IDs (one app can have several), never the IDs or what was added or removed: the number can stay the same.

        - `type: optional "claude_computer_use_allowed_apps_changed"`

          default: claude_computer_use_allowed_apps_changed

        - `current_value: optional number or null`

          Number of app IDs on the list immediately after this change. 0 means the list allows no app. Always set.

        - `previous_value: optional number or null`

          Number of app IDs on the list immediately before this change. Null means no list had been saved, or the stored list could not be read.

      - `ClaudeComputerUseAppListMode object`

        The choice of which app list applies to computer use was changed for the organization. Changing it keeps both lists.

        - `type: optional "claude_computer_use_app_list_mode"`

          default: claude_computer_use_app_list_mode

        - `current_value: optional "allowed_apps" or "denied_apps" or "unspecified" or null`

          The saved choice immediately after this change. Always set.

          - `"allowed_apps"`

          - `"denied_apps"`

          - `"unspecified"`

        - `previous_value: optional "allowed_apps" or "denied_apps" or "unspecified" or null`

          The saved choice immediately before this change. Null means no choice had been saved, or it could not be read.

          - `"allowed_apps"`

          - `"denied_apps"`

          - `"unspecified"`

      - `ComputerAccessEnabled object`

        The "Computer access" setting (whether members whose role allows it may let Claude reach the files, apps, and browser on their own computer from scheduled tasks, Claude on the web, or Claude for iOS and Android) was changed for the organization.

        - `type: optional "computer_access_enabled"`

          default: computer_access_enabled

        - `current_value: optional boolean or null`

          Setting value immediately after this change. Null means the saved value was cleared, so the organization's default applies again.

        - `previous_value: optional boolean or null`

          Setting value immediately before this change. Null means the setting had no saved value, so the organization's default applied.

      - `AskYourOrgEnabled object`

        The "Ask your org" setting, which lets members search across the organization's connected sources, was changed for the organization.

        - `type: optional "ask_your_org_enabled"`

          default: ask_your_org_enabled

        - `current_value: optional boolean or null`

          Setting value immediately after this change

        - `previous_value: optional boolean or null`

          Setting value immediately before this change. Null means the setting had not been set for the organization.

      - `ManagedMobileAppsEnabled object`

        The organization's "Mobile app restriction" setting was changed to allow or block Claude for Intune.

        - `type: optional "managed_mobile_apps_enabled"`

          default: managed_mobile_apps_enabled

        - `current_value: optional boolean or null`

          Setting value immediately after this change. False means the setting blocks Claude for Intune (option "Block all mobile apps"). True or null means it does not (options "No restriction" and "Block unmanaged apps").

        - `previous_value: optional boolean or null`

          Setting value immediately before this change. Null means the value had never been saved, which has the same effect as true.

      - `PublicMobileAppsEnabled object`

        The organization's "Mobile app restriction" setting was changed to allow or block Claude's mobile apps other than Claude for Intune, such as Claude for iOS and Claude for Android.

        - `type: optional "public_mobile_apps_enabled"`

          default: public_mobile_apps_enabled

        - `current_value: optional boolean or null`

          Setting value immediately after this change. False means the setting blocks Claude's mobile apps other than Claude for Intune, such as Claude for iOS and Claude for Android (options "Block unmanaged apps" and "Block all mobile apps"). True or null means it does not (option "No restriction").

        - `previous_value: optional boolean or null`

          Setting value immediately before this change. Null means the value had never been saved, which has the same effect as true.

      - `ClaudeForAppleWatchEnabled object`

        The setting that turns Claude for Apple Watch on or off for the organization was changed.

        - `type: optional "claude_for_apple_watch_enabled"`

          default: claude_for_apple_watch_enabled

        - `current_value: optional boolean or null`

          Setting value immediately after this change

        - `previous_value: optional boolean or null`

          Setting value immediately before this change. Null means the setting had not been set for the organization, so the plan default applied.

      - `ArtifactTypeWhiteboardEnabled object`

        The setting that lets members create Whiteboards, one of Anthropic's built-in Artifact types, was changed for the organization.

        - `type: optional "artifact_type_whiteboard_enabled"`

          default: artifact_type_whiteboard_enabled

        - `current_value: optional boolean or null`

          Setting value immediately after this change

        - `previous_value: optional boolean or null`

          Setting value immediately before this change. Null means the setting had not been set for the organization, so the plan default applied.

      - `ArtifactTypeSheetsEnabled object`

        The setting that lets members create Sheets, one of Anthropic's built-in Artifact types, was changed for the organization.

        - `type: optional "artifact_type_sheets_enabled"`

          default: artifact_type_sheets_enabled

        - `current_value: optional boolean or null`

          Setting value immediately after this change

        - `previous_value: optional boolean or null`

          Setting value immediately before this change. Null means the setting had not been set for the organization, so the plan default applied.

      - `ClaudeDataLiveSharingEnabled object`

        The Claude Data live sharing setting, which lets a member show an artifact's viewers results from the member's own connection, was changed for the organization.

        - `type: optional "claude_data_live_sharing_enabled"`

          default: claude_data_live_sharing_enabled

        - `current_value: optional boolean or null`

          Setting value immediately after this change

        - `previous_value: optional boolean or null`

          Setting value immediately before this change. Null means the setting had not been set for the organization, so its default applied.

      - `ClaudeDataCertifiedQueriesEnabled object`

        The Claude Data certified queries setting, which lets members mark queries as trusted for Claude to reuse, was changed for the organization.

        - `type: optional "claude_data_certified_queries_enabled"`

          default: claude_data_certified_queries_enabled

        - `current_value: optional boolean or null`

          Setting value immediately after this change

        - `previous_value: optional boolean or null`

          Setting value immediately before this change. Null means the setting had not been set for the organization, so its default applied.

      - `ClaudeDataCertifiedQueriesPluginID object`

        The plugin that holds the organization's Claude Data certified queries was chosen, changed or cleared.

        - `type: optional "claude_data_certified_queries_plugin_id"`

          default: claude_data_certified_queries_plugin_id

        - `current_value: optional string or null`

          Tagged ID of the plugin chosen immediately after this change. Null means the choice was cleared.

        - `previous_value: optional string or null`

          Tagged ID of the plugin chosen immediately before this change. Null means no plugin had been chosen, or its ID had not been recorded.

      - `OrganizationInstructions object`

        The organization instructions, standing instructions for Claude that apply to every member, were added, edited or cleared. This entry shows only whether instructions were saved, never their text.

        - `type: optional "organization_instructions"`

          default: organization_instructions

        - `current_value: optional boolean or null`

          True if the organization has instructions saved immediately after this change. Read with previous_value: false then true means that instructions were added, true then true that their text was edited, and true then false that they were cleared.

        - `previous_value: optional boolean or null`

          True if the organization had instructions saved immediately before this change

      - `ConnectorFileUploadsEnabled object`

        The setting that lets members send files to connectors was changed for the organization.

        - `type: optional "connector_file_uploads_enabled"`

          default: connector_file_uploads_enabled

        - `current_value: optional boolean or null`

          Setting value immediately after this change

        - `previous_value: optional boolean or null`

          Setting value immediately before this change. Null means the setting had not been set for the organization, so the plan default applied.

      - `ConnectorFileDownloadsEnabled object`

        The setting that lets members get files from connectors was changed for the organization.

        - `type: optional "connector_file_downloads_enabled"`

          default: connector_file_downloads_enabled

        - `current_value: optional boolean or null`

          Setting value immediately after this change

        - `previous_value: optional boolean or null`

          Setting value immediately before this change. Null means the setting had not been set for the organization, so the plan default applied.

      - `SkillsOverMcpEnabled object`

        The Skills over MCP setting, which lets members use the skills that connectors serve, was changed for the organization.

        - `type: optional "skills_over_mcp_enabled"`

          default: skills_over_mcp_enabled

        - `current_value: optional boolean or null`

          Setting value immediately after this change

        - `previous_value: optional boolean or null`

          Setting value immediately before this change. Null means the setting had not been set for the organization, so the default applied.

      - `ArtifactInstallAsAppEnabled object`

        The setting that lets members install artifacts as apps in Claude Desktop was changed for the organization.

        - `type: optional "artifact_install_as_app_enabled"`

          default: artifact_install_as_app_enabled

        - `current_value: optional boolean or null`

          Setting value immediately after this change

        - `previous_value: optional boolean or null`

          Setting value immediately before this change. Null means the setting had not been set for the organization, so the plan default applied.

      - `ArtifactAppPermissionsEnabled object`

        The setting that lets installed artifact apps ask members for desktop features, such as notifications and keyboard shortcuts, was changed for the organization.

        - `type: optional "artifact_app_permissions_enabled"`

          default: artifact_app_permissions_enabled

        - `current_value: optional boolean or null`

          Setting value immediately after this change

        - `previous_value: optional boolean or null`

          Setting value immediately before this change. Null means the setting had not been set for the organization, so the plan default applied.

      - `ArtifactAppFullAccessEnabled object`

        The setting that lets installed artifact apps ask members for full access to their computer was changed for the organization.

        - `type: optional "artifact_app_full_access_enabled"`

          default: artifact_app_full_access_enabled

        - `current_value: optional boolean or null`

          Setting value immediately after this change

        - `previous_value: optional boolean or null`

          Setting value immediately before this change. Null means the setting had not been set for the organization, so the plan default applied.

      - `CoworkLiveArtifactsEnabled object`

        The "Live Artifacts in Cowork" setting (whether members may use and share the pages Cowork saves on their computer) was changed for the organization.

        - `type: optional "cowork_live_artifacts_enabled"`

          default: cowork_live_artifacts_enabled

        - `current_value: optional boolean or null`

          Setting value immediately after this change

        - `previous_value: optional boolean or null`

          Setting value immediately before this change. Null means the setting had not been set for the organization.

      - `CoworkAutoModeByDefaultEnabled object`

        The "Start new tasks in 'Automatically approve' mode" setting was changed for the organization. While it is off, new tasks don't start in that mode by default. While it is on or not set, Anthropic's default applies.

        - `type: optional "cowork_auto_mode_by_default_enabled"`

          default: cowork_auto_mode_by_default_enabled

        - `current_value: optional boolean or null`

          Setting value immediately after this change

        - `previous_value: optional boolean or null`

          Setting value immediately before this change. Null means the setting had not been set for the organization.

      - `CoordinatedProjectsEnabled object`

        The "Project coordinator" setting (whether members may work in projects that Claude coordinates, those whose `is_coordinated` is true) was changed for the organization.

        - `type: optional "coordinated_projects_enabled"`

          default: coordinated_projects_enabled

        - `current_value: optional boolean or null`

          Setting value immediately after this change

        - `previous_value: optional boolean or null`

          Setting value immediately before this change. Null means the setting had not been set for the organization, so the plan default applied.

      - `ClaudeScienceLocalExecutionEnabled object`

        The setting that lets members have Claude Science run code on their own computer, in the Claude desktop app's virtual machine, was changed for the organization.

        - `type: optional "claude_science_local_execution_enabled"`

          default: claude_science_local_execution_enabled

        - `current_value: optional boolean or null`

          Setting value immediately after this change

        - `previous_value: optional boolean or null`

          Setting value immediately before this change

      - `ClaudeScienceCloudExecutionDisabled object`

        The setting that keeps Claude Science from running code in Anthropic-hosted cloud environments was changed for the organization.

        - `type: optional "claude_science_cloud_execution_disabled"`

          default: claude_science_cloud_execution_disabled

        - `current_value: optional boolean or null`

          Setting value immediately after this change

        - `previous_value: optional boolean or null`

          Setting value immediately before this change. Null means the setting had not been set for the organization, so it did not restrict Claude Science.

      - `ClaudeScienceAutoReviewEnabled object`

        The setting that lets members turn on Claude Science auto-review was changed for the organization.

        - `type: optional "claude_science_auto_review_enabled"`

          default: claude_science_auto_review_enabled

        - `current_value: optional boolean or null`

          Setting value immediately after this change

        - `previous_value: optional boolean or null`

          Setting value immediately before this change. Null means the setting had not been set for the organization, so the default applied.

      - `ClaudeScienceSavedWorkImportEnabled object`

        The setting that lets members add Claude Science app work saved on their computer to Claude was changed for the organization.

        - `type: optional "claude_science_saved_work_import_enabled"`

          default: claude_science_saved_work_import_enabled

        - `current_value: optional boolean or null`

          Setting value immediately after this change

        - `previous_value: optional boolean or null`

          Setting value immediately before this change

      - `PluginListedWebRequestsEnabled object`

        The "Allow plugin-listed web requests" setting, which lets plugins make the web requests they list, was changed for the organization.

        - `type: optional "plugin_listed_web_requests_enabled"`

          default: plugin_listed_web_requests_enabled

        - `current_value: optional boolean or null`

          Setting value immediately after this change

        - `previous_value: optional boolean or null`

          Setting value immediately before this change. Null means the setting had not been set for the organization, so the default (off) applied.

      - `MemberChatAPIKeysEnabled object`

        The setting that lets members save their own API keys for the sites that plugins use in their chats was changed for the organization.

        - `type: optional "member_chat_api_keys_enabled"`

          default: member_chat_api_keys_enabled

        - `current_value: optional boolean or null`

          Setting value immediately after this change

        - `previous_value: optional boolean or null`

          Setting value immediately before this change. Null means the setting had not been set for the organization, so the organization's default applied.

      - `ClaudeCodePersonalEnvironmentsDisabled object`

        The Claude Code setting that stops members from creating personal Anthropic-hosted environments was changed for the organization.

        - `type: optional "claude_code_personal_environments_disabled"`

          default: claude_code_personal_environments_disabled

        - `current_value: optional boolean or null`

          Setting value immediately after this change

        - `previous_value: optional boolean or null`

          Setting value immediately before this change

      - `ClaudeCodeSelfHostedEnvironmentsEnabled object`

        The Claude Code self-hosted environments setting was changed for the organization.

        - `type: optional "claude_code_self_hosted_environments_enabled"`

          default: claude_code_self_hosted_environments_enabled

        - `current_value: optional boolean or null`

          Setting value immediately after this change

        - `previous_value: optional boolean or null`

          Setting value immediately before this change. Null or absent means the setting had not been set for the organization, so the default (off) applied.

      - `ClaudeCodeMcpEventsEnabled object`

        The setting that lets members have Claude Code watch MCP servers for events and act on them was changed for the organization.

        - `type: optional "claude_code_mcp_events_enabled"`

          default: claude_code_mcp_events_enabled

        - `current_value: optional boolean or null`

          Setting value immediately after this change

        - `previous_value: optional boolean or null`

          Setting value immediately before this change. Null means the setting had not been set for the organization, so the default applied.

      - `ClaudeCodeDesktopMobileSimulatorsEnabled object`

        The setting that lets members, and Claude on their behalf, use mobile simulators in Claude Code Desktop was changed for the organization.

        - `type: optional "claude_code_desktop_mobile_simulators_enabled"`

          default: claude_code_desktop_mobile_simulators_enabled

        - `current_value: optional boolean or null`

          Setting value immediately after this change

        - `previous_value: optional boolean or null`

          Setting value immediately before this change. Null means the setting had no saved value, so the organization's default applied.

      - `ArtifactConnectorsEnabled object`

        The setting that lets artifacts use connectors was changed for the organization.

        - `type: optional "artifact_connectors_enabled"`

          default: artifact_connectors_enabled

        - `current_value: optional boolean or null`

          Setting value immediately after this change

        - `previous_value: optional boolean or null`

          Setting value immediately before this change. Null means the setting had not been set for the organization, so its default applied.

      - `ThirdPartyInteractiveContentEnabled object`

        The setting that lets Claude display maps, images and other visual content from third-party services was changed for the organization.

        - `type: optional "third_party_interactive_content_enabled"`

          default: third_party_interactive_content_enabled

        - `current_value: optional boolean or null`

          Setting value immediately after this change

        - `previous_value: optional boolean or null`

          Setting value immediately before this change. Null means the setting had not been set for the organization, so its default applied.

      - `ClaudeMeetingsEnabled object`

        The Claude Meetings setting, which lets members add Claude to their meetings, was changed for the organization.

        - `type: optional "claude_meetings_enabled"`

          default: claude_meetings_enabled

        - `current_value: optional boolean or null`

          Setting value immediately after this change

        - `previous_value: optional boolean or null`

          Setting value immediately before this change. Null means the setting had not been set for the organization, so its default applied.

      - `ClaudeMeetingsExternalGuestsEnabled object`

        The setting that lets Claude join meetings that include people from outside the organization was changed for the organization.

        - `type: optional "claude_meetings_external_guests_enabled"`

          default: claude_meetings_external_guests_enabled

        - `current_value: optional boolean or null`

          Setting value immediately after this change

        - `previous_value: optional boolean or null`

          Setting value immediately before this change. Null means the setting had not been set for the organization, so its default applied.

      - `ClaudeMeetingsMemberConnectorsEnabled object`

        The setting that lets Claude use a member's connectors when that member asks during a meeting was changed for the organization.

        - `type: optional "claude_meetings_member_connectors_enabled"`

          default: claude_meetings_member_connectors_enabled

        - `current_value: optional boolean or null`

          Setting value immediately after this change

        - `previous_value: optional boolean or null`

          Setting value immediately before this change. Null means the setting had not been set for the organization, so its default applied.

      - `CodeExecutionEnabled object`

        The code execution setting, which lets Claude run code and create files, was changed for the organization.

        - `type: optional "code_execution_enabled"`

          default: code_execution_enabled

        - `current_value: optional boolean or null`

          Setting value immediately after this change

        - `previous_value: optional boolean or null`

          Setting value immediately before this change. Null means the setting had not been set for the organization.

      - `VoiceModeEnabled object`

        The setting that allows voice mode (spoken conversations with Claude) was changed for the organization.

        - `type: optional "voice_mode_enabled"`

          default: voice_mode_enabled

        - `current_value: optional boolean or null`

          Setting value immediately after this change

        - `previous_value: optional boolean or null`

          Setting value immediately before this change. Null means the setting had not been set for the organization, so its default applied.

      - `ClaudeMeetingsVoiceRequestsEnabled object`

        The setting that lets members ask Claude out loud, in meetings, for what needs their connectors was changed for the organization.

        - `type: optional "claude_meetings_voice_requests_enabled"`

          default: claude_meetings_voice_requests_enabled

        - `current_value: optional boolean or null`

          Setting value immediately after this change

        - `previous_value: optional boolean or null`

          Setting value immediately before this change. Null means the setting had not been set for the organization, so the plan default applied.

      - `ClaudeMeetingsTrustedGuestsEnabled object`

        The setting that allows trusted guests, people from outside the organization whom a member trusts, was changed.

        - `type: optional "claude_meetings_trusted_guests_enabled"`

          default: claude_meetings_trusted_guests_enabled

        - `current_value: optional boolean or null`

          Setting value immediately after this change

        - `previous_value: optional boolean or null`

          Setting value immediately before this change. Null means the setting had not been set for the organization, so the plan default applied.

      - `ClaudeMeetingsReplyLimitMembers object`

        The limit on how replies from members' connectors post, in meetings with only members and trusted guests, was changed.

        - `type: optional "claude_meetings_reply_limit_members"`

          default: claude_meetings_reply_limit_members

        - `current_value: optional "members_choose" or "never_post" or "require_review" or "unspecified" or null`

          Setting value immediately after this change

          - `"members_choose"`

          - `"never_post"`

          - `"require_review"`

          - `"unspecified"`

        - `previous_value: optional "members_choose" or "never_post" or "require_review" or "unspecified" or null`

          Setting value immediately before this change. Null means the setting had not been set for the organization, so members chose.

          - `"members_choose"`

          - `"never_post"`

          - `"require_review"`

          - `"unspecified"`

      - `ClaudeMeetingsReplyLimitGuests object`

        The limit on how replies from members' connectors post, in meetings with other external guests, was changed.

        - `type: optional "claude_meetings_reply_limit_guests"`

          default: claude_meetings_reply_limit_guests

        - `current_value: optional "members_choose" or "never_post" or "require_review" or "unspecified" or null`

          Setting value immediately after this change

          - `"members_choose"`

          - `"never_post"`

          - `"require_review"`

          - `"unspecified"`

        - `previous_value: optional "members_choose" or "never_post" or "require_review" or "unspecified" or null`

          Setting value immediately before this change. Null means the setting had not been set for the organization, so the default applied.

          - `"members_choose"`

          - `"never_post"`

          - `"require_review"`

          - `"unspecified"`

      - `ArtifactMotionRecordEnabled object`

        The setting that lets members record their screen, camera and microphone and add the recording to a Motion piece was changed for the organization.

        - `type: optional "artifact_motion_record_enabled"`

          default: artifact_motion_record_enabled

        - `current_value: optional boolean or null`

          Setting value immediately after this change

        - `previous_value: optional boolean or null`

          Setting value immediately before this change. Null means the setting had not been set for the organization, so the plan default applied.

      - `ClaudeMeetingsGuestCallLimit object`

        The most that Claude may do in meetings with other external guests was changed: answer, answer once a member approves it, or only transcribe.

        - `type: optional "claude_meetings_guest_call_limit"`

          default: claude_meetings_guest_call_limit

        - `current_value: optional "answers" or "asks_first" or "only_transcribes" or "unspecified" or null`

          Setting value immediately after this change

          - `"answers"`

          - `"asks_first"`

          - `"only_transcribes"`

          - `"unspecified"`

        - `previous_value: optional "answers" or "asks_first" or "only_transcribes" or "unspecified" or null`

          Setting value immediately before this change. Null means the setting had not been set for the organization, so the default applied.

          - `"answers"`

          - `"asks_first"`

          - `"only_transcribes"`

          - `"unspecified"`

      - `ClaudeMeetingsAutoJoinDefaultEnabled object`

        The setting for whether Auto-join in Claude Meetings is preselected and offered to members who have not chosen was changed for the organization.

        - `type: optional "claude_meetings_auto_join_default_enabled"`

          default: claude_meetings_auto_join_default_enabled

        - `current_value: optional boolean or null`

          Setting value immediately after this change

        - `previous_value: optional boolean or null`

          Setting value immediately before this change. Null means the setting had not been set for the organization, so it was on.

      - `ClaudeInXcodeEnabled object`

        The setting that lets members use Claude in Xcode was changed for the organization.

        - `type: optional "claude_in_xcode_enabled"`

          default: claude_in_xcode_enabled

        - `current_value: optional boolean or null`

          Setting value immediately after this change

        - `previous_value: optional boolean or null`

          Setting value immediately before this change. Null means the setting had not been set for the organization, so the default applied.

    - `id: optional string`

      Unique identifier for the activity e.g. 'activity_abcd1234'

    - `attestations: optional array of object`

      Legal attestations given with this change, such as "safe_for_phi"; empty when the request carried none.

      - `type: string`

        Attestation type, such as "safe_for_phi" (acceptance of the HIPAA notice shown for the change).

      - `content_hash: string`

        Digest of the legal text that was accepted, identifying its version, as the actor's client reported it (not verified against a known document).

    - `created_at: optional string`

      When this activity occurred.

      format: date-time

    - `organization_id: optional string or null`

      Organization ID this activity is associated with

    - `organization_uuid: optional string or null`

      Organization UUID where the activity occurred. Null when the activity is not tied to an organization (for example, login and logout events or calls to the Compliance API).

  - `OwnedProjectsAccessRestored object`

    Access to owned projects was restored.

    - `type: optional "owned_projects_access_restored"`

      default: owned_projects_access_restored

    - `actor: APIActor or UserActor or UnauthenticatedUserActor or 9 more`

      - `APIActor object`

        - `type: optional "api_actor"`

          default: api_actor

        - `api_key_id: string`

        - `ip_address: string`

        - `user_agent: string`

      - `UserActor object`

        - `type: optional "user_actor"`

          default: user_actor

        - `email_address: string`

          format: email

        - `ip_address: string`

        - `user_agent: string`

        - `user_id: string`

      - `UnauthenticatedUserActor object`

        - `type: optional "unauthenticated_user_actor"`

          default: unauthenticated_user_actor

        - `ip_address: string`

        - `user_agent: string`

        - `unauthenticated_email_address: optional string or null`

          format: email

      - `AnthropicActor object`

        - `type: optional "anthropic_actor"`

          default: anthropic_actor

        - `email_address: optional string or null`

          format: email

      - `SystemActor object`

        Automated background processing performed by Anthropic systems, acting
        without a user or customer credential.

        - `type: optional "system_actor"`

          default: system_actor

        - `service: optional string or null`

          Name of the automated process that performed the action, when known.

      - `AgentActor object`

        An agent acting under its own identity rather than a user's.

        - `type: optional "agent_actor"`

          default: agent_actor

        - `agent_id: string`

          The agent's ID, such as "cagt_01HX...".

      - `AdminAPIKeyActor object`

        - `type: optional "admin_api_key_actor"`

          default: admin_api_key_actor

        - `admin_api_key_id: string`

        - `ip_address: string`

        - `user_agent: string`

      - `ServiceAccountActor object`

        - `type: optional "service_account_actor"`

          default: service_account_actor

        - `ip_address: string`

        - `service_account_id: string`

        - `user_agent: string`

      - `ScimDirectorySyncActor object`

        - `type: optional "scim_directory_sync_actor"`

          default: scim_directory_sync_actor

        - `directory_id: string`

        - `workos_event_id: string`

        - `idp_connection_type: optional string or null`

      - `FederatedIdentityActor object`

        A federated external workload authenticated via a verified OIDC token.

        Carries the verified issuer, subject, and audience claims from the
        presented JWT.

        - `type: optional "federated_identity_actor"`

          default: federated_identity_actor

        - `issuer: string`

        - `subject: string`

        - `audience: optional array of string`

        - `ip_address: optional string or null`

        - `user_agent: optional string or null`

      - `FederatedActor object`

        An external identity asserted by a trusted provider — a cloud-provider
        gateway or a customer-registered federation issuer — acting without an
        Anthropic-provisioned account or service account.

        - `type: optional "federated_actor"`

          default: federated_actor

        - `provider: Aws or Azure or Gcp or Oidc`

          - `Aws object`

            Asserting party: the AWS account the organization is bound to.

            - `type: optional "aws"`

              default: aws

            - `account_id: string`

            - `signed_principal: string`

              The AWS-signed ARN of the IAM principal that requested the token.

          - `Azure object`

            Asserting party: the Azure subscription the organization is bound to.

            - `type: optional "azure"`

              default: azure

            - `subscription_id: string`

          - `Gcp object`

            Asserting party: the GCP project the organization is bound to.

            - `type: optional "gcp"`

              default: gcp

            - `project_number: string`

          - `Oidc object`

            Asserting party: a customer-registered OIDC federation issuer.

            - `type: optional "oidc"`

              default: oidc

            - `issuer: optional string or null`

              The federation issuer's URL. Null when the presented credential failed verification.

        - `ip_address: optional string or null`

        - `subject: optional string or null`

          The provider's verified identifier for the caller; its form depends on the provider.

        - `user_agent: optional string or null`

      - `AttestedDeviceActor object`

        An attested mobile device authenticated via Apple App Attest.

        - `type: optional "attested_device_actor"`

          default: attested_device_actor

        - `external_client_id: string`

        - `kid_hash: string`

        - `ip_address: optional string or null`

        - `user_agent: optional string or null`

    - `id: optional string`

      Unique identifier for the activity e.g. 'activity_abcd1234'

    - `created_at: optional string`

      When this activity occurred.

      format: date-time

    - `organization_id: optional string or null`

      Organization ID this activity is associated with

    - `organization_uuid: optional string or null`

      Organization UUID where the activity occurred. Null when the activity is not tied to an organization (for example, login and logout events or calls to the Compliance API).

    - `user_id: optional string or null`

      Tagged ID of the member whose access to their owned projects was restored, when known.

  - `ParentOrganizationCentralizedManagementEnrolled object`

    A parent organization was enrolled in centralized management.

    - `type: optional "parent_organization_centralized_management_enrolled"`

      default: parent_organization_centralized_management_enrolled

    - `actor: APIActor or UserActor or UnauthenticatedUserActor or 9 more`

      - `APIActor object`

        - `type: optional "api_actor"`

          default: api_actor

        - `api_key_id: string`

        - `ip_address: string`

        - `user_agent: string`

      - `UserActor object`

        - `type: optional "user_actor"`

          default: user_actor

        - `email_address: string`

          format: email

        - `ip_address: string`

        - `user_agent: string`

        - `user_id: string`

      - `UnauthenticatedUserActor object`

        - `type: optional "unauthenticated_user_actor"`

          default: unauthenticated_user_actor

        - `ip_address: string`

        - `user_agent: string`

        - `unauthenticated_email_address: optional string or null`

          format: email

      - `AnthropicActor object`

        - `type: optional "anthropic_actor"`

          default: anthropic_actor

        - `email_address: optional string or null`

          format: email

      - `SystemActor object`

        Automated background processing performed by Anthropic systems, acting
        without a user or customer credential.

        - `type: optional "system_actor"`

          default: system_actor

        - `service: optional string or null`

          Name of the automated process that performed the action, when known.

      - `AgentActor object`

        An agent acting under its own identity rather than a user's.

        - `type: optional "agent_actor"`

          default: agent_actor

        - `agent_id: string`

          The agent's ID, such as "cagt_01HX...".

      - `AdminAPIKeyActor object`

        - `type: optional "admin_api_key_actor"`

          default: admin_api_key_actor

        - `admin_api_key_id: string`

        - `ip_address: string`

        - `user_agent: string`

      - `ServiceAccountActor object`

        - `type: optional "service_account_actor"`

          default: service_account_actor

        - `ip_address: string`

        - `service_account_id: string`

        - `user_agent: string`

      - `ScimDirectorySyncActor object`

        - `type: optional "scim_directory_sync_actor"`

          default: scim_directory_sync_actor

        - `directory_id: string`

        - `workos_event_id: string`

        - `idp_connection_type: optional string or null`

      - `FederatedIdentityActor object`

        A federated external workload authenticated via a verified OIDC token.

        Carries the verified issuer, subject, and audience claims from the
        presented JWT.

        - `type: optional "federated_identity_actor"`

          default: federated_identity_actor

        - `issuer: string`

        - `subject: string`

        - `audience: optional array of string`

        - `ip_address: optional string or null`

        - `user_agent: optional string or null`

      - `FederatedActor object`

        An external identity asserted by a trusted provider — a cloud-provider
        gateway or a customer-registered federation issuer — acting without an
        Anthropic-provisioned account or service account.

        - `type: optional "federated_actor"`

          default: federated_actor

        - `provider: Aws or Azure or Gcp or Oidc`

          - `Aws object`

            Asserting party: the AWS account the organization is bound to.

            - `type: optional "aws"`

              default: aws

            - `account_id: string`

            - `signed_principal: string`

              The AWS-signed ARN of the IAM principal that requested the token.

          - `Azure object`

            Asserting party: the Azure subscription the organization is bound to.

            - `type: optional "azure"`

              default: azure

            - `subscription_id: string`

          - `Gcp object`

            Asserting party: the GCP project the organization is bound to.

            - `type: optional "gcp"`

              default: gcp

            - `project_number: string`

          - `Oidc object`

            Asserting party: a customer-registered OIDC federation issuer.

            - `type: optional "oidc"`

              default: oidc

            - `issuer: optional string or null`

              The federation issuer's URL. Null when the presented credential failed verification.

        - `ip_address: optional string or null`

        - `subject: optional string or null`

          The provider's verified identifier for the caller; its form depends on the provider.

        - `user_agent: optional string or null`

      - `AttestedDeviceActor object`

        An attested mobile device authenticated via Apple App Attest.

        - `type: optional "attested_device_actor"`

          default: attested_device_actor

        - `external_client_id: string`

        - `kid_hash: string`

        - `ip_address: optional string or null`

        - `user_agent: optional string or null`

    - `parent_organization_id: string`

      The parent organization that was enrolled in centralized management.

    - `id: optional string`

      Unique identifier for the activity e.g. 'activity_abcd1234'

    - `created_at: optional string`

      When this activity occurred.

      format: date-time

    - `members: optional array of object`

      The members granted parent-organization roles at enrollment.

      - `role: "admin" or "owner" or "unspecified"`

        The parent-organization role held.

        - `"admin"`

        - `"owner"`

        - `"unspecified"`

      - `user_id: string`

        Tagged ID of the member's account.

    - `organization_id: optional string or null`

      Organization ID this activity is associated with

    - `organization_uuid: optional string or null`

      Organization UUID where the activity occurred. Null when the activity is not tied to an organization (for example, login and logout events or calls to the Compliance API).

  - `ParentOrganizationCentralizedManagementOrganizationUpdated object`

    An organization's approval of its parent organization's Centralized Management setup changed, or its administrators were reminded to approve.

    - `type: optional "parent_organization_centralized_management_organization_updated"`

      default: parent_organization_centralized_management_organization_updated

    - `action: "approval_withdrawn" or "approved" or "force_included" or 3 more`

      How the organization's approval changed.

      - `"approval_withdrawn"`

      - `"approved"`

      - `"force_included"`

      - `"joined"`

      - `"reminder_sent"`

      - `"unspecified"`

    - `actor: APIActor or UserActor or UnauthenticatedUserActor or 9 more`

      - `APIActor object`

        - `type: optional "api_actor"`

          default: api_actor

        - `api_key_id: string`

        - `ip_address: string`

        - `user_agent: string`

      - `UserActor object`

        - `type: optional "user_actor"`

          default: user_actor

        - `email_address: string`

          format: email

        - `ip_address: string`

        - `user_agent: string`

        - `user_id: string`

      - `UnauthenticatedUserActor object`

        - `type: optional "unauthenticated_user_actor"`

          default: unauthenticated_user_actor

        - `ip_address: string`

        - `user_agent: string`

        - `unauthenticated_email_address: optional string or null`

          format: email

      - `AnthropicActor object`

        - `type: optional "anthropic_actor"`

          default: anthropic_actor

        - `email_address: optional string or null`

          format: email

      - `SystemActor object`

        Automated background processing performed by Anthropic systems, acting
        without a user or customer credential.

        - `type: optional "system_actor"`

          default: system_actor

        - `service: optional string or null`

          Name of the automated process that performed the action, when known.

      - `AgentActor object`

        An agent acting under its own identity rather than a user's.

        - `type: optional "agent_actor"`

          default: agent_actor

        - `agent_id: string`

          The agent's ID, such as "cagt_01HX...".

      - `AdminAPIKeyActor object`

        - `type: optional "admin_api_key_actor"`

          default: admin_api_key_actor

        - `admin_api_key_id: string`

        - `ip_address: string`

        - `user_agent: string`

      - `ServiceAccountActor object`

        - `type: optional "service_account_actor"`

          default: service_account_actor

        - `ip_address: string`

        - `service_account_id: string`

        - `user_agent: string`

      - `ScimDirectorySyncActor object`

        - `type: optional "scim_directory_sync_actor"`

          default: scim_directory_sync_actor

        - `directory_id: string`

        - `workos_event_id: string`

        - `idp_connection_type: optional string or null`

      - `FederatedIdentityActor object`

        A federated external workload authenticated via a verified OIDC token.

        Carries the verified issuer, subject, and audience claims from the
        presented JWT.

        - `type: optional "federated_identity_actor"`

          default: federated_identity_actor

        - `issuer: string`

        - `subject: string`

        - `audience: optional array of string`

        - `ip_address: optional string or null`

        - `user_agent: optional string or null`

      - `FederatedActor object`

        An external identity asserted by a trusted provider — a cloud-provider
        gateway or a customer-registered federation issuer — acting without an
        Anthropic-provisioned account or service account.

        - `type: optional "federated_actor"`

          default: federated_actor

        - `provider: Aws or Azure or Gcp or Oidc`

          - `Aws object`

            Asserting party: the AWS account the organization is bound to.

            - `type: optional "aws"`

              default: aws

            - `account_id: string`

            - `signed_principal: string`

              The AWS-signed ARN of the IAM principal that requested the token.

          - `Azure object`

            Asserting party: the Azure subscription the organization is bound to.

            - `type: optional "azure"`

              default: azure

            - `subscription_id: string`

          - `Gcp object`

            Asserting party: the GCP project the organization is bound to.

            - `type: optional "gcp"`

              default: gcp

            - `project_number: string`

          - `Oidc object`

            Asserting party: a customer-registered OIDC federation issuer.

            - `type: optional "oidc"`

              default: oidc

            - `issuer: optional string or null`

              The federation issuer's URL. Null when the presented credential failed verification.

        - `ip_address: optional string or null`

        - `subject: optional string or null`

          The provider's verified identifier for the caller; its form depends on the provider.

        - `user_agent: optional string or null`

      - `AttestedDeviceActor object`

        An attested mobile device authenticated via Apple App Attest.

        - `type: optional "attested_device_actor"`

          default: attested_device_actor

        - `external_client_id: string`

        - `kid_hash: string`

        - `ip_address: optional string or null`

        - `user_agent: optional string or null`

    - `parent_organization_id: string`

      The parent organization running the setup, e.g. "parent_org_01HX...".

    - `id: optional string`

      Unique identifier for the activity e.g. 'activity_abcd1234'

    - `created_at: optional string`

      When this activity occurred.

      format: date-time

    - `organization_id: optional string or null`

      Organization ID this activity is associated with

    - `organization_uuid: optional string or null`

      Organization UUID where the activity occurred. Null when the activity is not tied to an organization (for example, login and logout events or calls to the Compliance API).

    - `set_changed_at: optional string or null`

      The version of the proposed administrators the approval, withdrawal or inclusion applied to (absent for reminders).

      format: date-time

    - `target_organization_uuid: optional string or null`

      The UUID of the organization whose approval changed. Not set on events recorded before this field existed.

    - `target_organization_id: string`

      **Deprecated**

      The organization whose approval changed, e.g. "org_01HX...". Deprecated: use target_organization_uuid instead.

  - `ParentOrganizationCentralizedManagementSetupUpdated object`

    The Centralized Management setup of a parent organization changed: it was started or abandoned, its proposed administrators changed, its remaining organizations were force approved, or it completed.

    - `type: optional "parent_organization_centralized_management_setup_updated"`

      default: parent_organization_centralized_management_setup_updated

    - `action: "abandoned" or "child_joined" or "completed" or 7 more`

      How the setup changed.

      - `"abandoned"`

      - `"child_joined"`

      - `"completed"`

      - `"force_approved"`

      - `"nominee_added"`

      - `"nominee_removed"`

      - `"nominee_role_changed"`

      - `"restarted"`

      - `"started"`

      - `"unspecified"`

    - `actor: APIActor or UserActor or UnauthenticatedUserActor or 9 more`

      - `APIActor object`

        - `type: optional "api_actor"`

          default: api_actor

        - `api_key_id: string`

        - `ip_address: string`

        - `user_agent: string`

      - `UserActor object`

        - `type: optional "user_actor"`

          default: user_actor

        - `email_address: string`

          format: email

        - `ip_address: string`

        - `user_agent: string`

        - `user_id: string`

      - `UnauthenticatedUserActor object`

        - `type: optional "unauthenticated_user_actor"`

          default: unauthenticated_user_actor

        - `ip_address: string`

        - `user_agent: string`

        - `unauthenticated_email_address: optional string or null`

          format: email

      - `AnthropicActor object`

        - `type: optional "anthropic_actor"`

          default: anthropic_actor

        - `email_address: optional string or null`

          format: email

      - `SystemActor object`

        Automated background processing performed by Anthropic systems, acting
        without a user or customer credential.

        - `type: optional "system_actor"`

          default: system_actor

        - `service: optional string or null`

          Name of the automated process that performed the action, when known.

      - `AgentActor object`

        An agent acting under its own identity rather than a user's.

        - `type: optional "agent_actor"`

          default: agent_actor

        - `agent_id: string`

          The agent's ID, such as "cagt_01HX...".

      - `AdminAPIKeyActor object`

        - `type: optional "admin_api_key_actor"`

          default: admin_api_key_actor

        - `admin_api_key_id: string`

        - `ip_address: string`

        - `user_agent: string`

      - `ServiceAccountActor object`

        - `type: optional "service_account_actor"`

          default: service_account_actor

        - `ip_address: string`

        - `service_account_id: string`

        - `user_agent: string`

      - `ScimDirectorySyncActor object`

        - `type: optional "scim_directory_sync_actor"`

          default: scim_directory_sync_actor

        - `directory_id: string`

        - `workos_event_id: string`

        - `idp_connection_type: optional string or null`

      - `FederatedIdentityActor object`

        A federated external workload authenticated via a verified OIDC token.

        Carries the verified issuer, subject, and audience claims from the
        presented JWT.

        - `type: optional "federated_identity_actor"`

          default: federated_identity_actor

        - `issuer: string`

        - `subject: string`

        - `audience: optional array of string`

        - `ip_address: optional string or null`

        - `user_agent: optional string or null`

      - `FederatedActor object`

        An external identity asserted by a trusted provider — a cloud-provider
        gateway or a customer-registered federation issuer — acting without an
        Anthropic-provisioned account or service account.

        - `type: optional "federated_actor"`

          default: federated_actor

        - `provider: Aws or Azure or Gcp or Oidc`

          - `Aws object`

            Asserting party: the AWS account the organization is bound to.

            - `type: optional "aws"`

              default: aws

            - `account_id: string`

            - `signed_principal: string`

              The AWS-signed ARN of the IAM principal that requested the token.

          - `Azure object`

            Asserting party: the Azure subscription the organization is bound to.

            - `type: optional "azure"`

              default: azure

            - `subscription_id: string`

          - `Gcp object`

            Asserting party: the GCP project the organization is bound to.

            - `type: optional "gcp"`

              default: gcp

            - `project_number: string`

          - `Oidc object`

            Asserting party: a customer-registered OIDC federation issuer.

            - `type: optional "oidc"`

              default: oidc

            - `issuer: optional string or null`

              The federation issuer's URL. Null when the presented credential failed verification.

        - `ip_address: optional string or null`

        - `subject: optional string or null`

          The provider's verified identifier for the caller; its form depends on the provider.

        - `user_agent: optional string or null`

      - `AttestedDeviceActor object`

        An attested mobile device authenticated via Apple App Attest.

        - `type: optional "attested_device_actor"`

          default: attested_device_actor

        - `external_client_id: string`

        - `kid_hash: string`

        - `ip_address: optional string or null`

        - `user_agent: optional string or null`

    - `parent_organization_id: string`

      The parent organization whose setup changed, e.g. "parent_org_01HX...".

    - `id: optional string`

      Unique identifier for the activity e.g. 'activity_abcd1234'

    - `created_at: optional string`

      When this activity occurred.

      format: date-time

    - `nominated_via_organization_uuid: optional string or null`

      The UUID of the organization the administrator was proposed through (nominee_added). Not set on events recorded before this field existed.

    - `nominee_account_id: optional string or null`

      The administrator added to or removed from the proposed administrators, or whose role changed (nominee_added, nominee_removed, nominee_role_changed), e.g. "user_01HX...".

    - `nominee_role: optional "admin" or "owner" or "unspecified" or null`

      The role the administrator is proposed for (nominee_added, nominee_role_changed).

      - `"admin"`

      - `"owner"`

      - `"unspecified"`

    - `organization_id: optional string or null`

      Organization ID this activity is associated with

    - `organization_uuid: optional string or null`

      Organization UUID where the activity occurred. Null when the activity is not tied to an organization (for example, login and logout events or calls to the Compliance API).

    - `set_changed_at: optional string or null`

      When the proposed administrators last changed as of this event; events sharing this value belong to the same version of the proposed administrators.

      format: date-time

    - `nominated_via_organization_id: optional string or null`

      **Deprecated**

      The organization the administrator was proposed through (nominee_added), e.g. "org_01HX...". Deprecated: use nominated_via_organization_uuid instead.

  - `ParentOrganizationCentralizedManagementUnenrolled object`

    A parent organization was unenrolled from centralized management.

    - `type: optional "parent_organization_centralized_management_unenrolled"`

      default: parent_organization_centralized_management_unenrolled

    - `actor: APIActor or UserActor or UnauthenticatedUserActor or 9 more`

      - `APIActor object`

        - `type: optional "api_actor"`

          default: api_actor

        - `api_key_id: string`

        - `ip_address: string`

        - `user_agent: string`

      - `UserActor object`

        - `type: optional "user_actor"`

          default: user_actor

        - `email_address: string`

          format: email

        - `ip_address: string`

        - `user_agent: string`

        - `user_id: string`

      - `UnauthenticatedUserActor object`

        - `type: optional "unauthenticated_user_actor"`

          default: unauthenticated_user_actor

        - `ip_address: string`

        - `user_agent: string`

        - `unauthenticated_email_address: optional string or null`

          format: email

      - `AnthropicActor object`

        - `type: optional "anthropic_actor"`

          default: anthropic_actor

        - `email_address: optional string or null`

          format: email

      - `SystemActor object`

        Automated background processing performed by Anthropic systems, acting
        without a user or customer credential.

        - `type: optional "system_actor"`

          default: system_actor

        - `service: optional string or null`

          Name of the automated process that performed the action, when known.

      - `AgentActor object`

        An agent acting under its own identity rather than a user's.

        - `type: optional "agent_actor"`

          default: agent_actor

        - `agent_id: string`

          The agent's ID, such as "cagt_01HX...".

      - `AdminAPIKeyActor object`

        - `type: optional "admin_api_key_actor"`

          default: admin_api_key_actor

        - `admin_api_key_id: string`

        - `ip_address: string`

        - `user_agent: string`

      - `ServiceAccountActor object`

        - `type: optional "service_account_actor"`

          default: service_account_actor

        - `ip_address: string`

        - `service_account_id: string`

        - `user_agent: string`

      - `ScimDirectorySyncActor object`

        - `type: optional "scim_directory_sync_actor"`

          default: scim_directory_sync_actor

        - `directory_id: string`

        - `workos_event_id: string`

        - `idp_connection_type: optional string or null`

      - `FederatedIdentityActor object`

        A federated external workload authenticated via a verified OIDC token.

        Carries the verified issuer, subject, and audience claims from the
        presented JWT.

        - `type: optional "federated_identity_actor"`

          default: federated_identity_actor

        - `issuer: string`

        - `subject: string`

        - `audience: optional array of string`

        - `ip_address: optional string or null`

        - `user_agent: optional string or null`

      - `FederatedActor object`

        An external identity asserted by a trusted provider — a cloud-provider
        gateway or a customer-registered federation issuer — acting without an
        Anthropic-provisioned account or service account.

        - `type: optional "federated_actor"`

          default: federated_actor

        - `provider: Aws or Azure or Gcp or Oidc`

          - `Aws object`

            Asserting party: the AWS account the organization is bound to.

            - `type: optional "aws"`

              default: aws

            - `account_id: string`

            - `signed_principal: string`

              The AWS-signed ARN of the IAM principal that requested the token.

          - `Azure object`

            Asserting party: the Azure subscription the organization is bound to.

            - `type: optional "azure"`

              default: azure

            - `subscription_id: string`

          - `Gcp object`

            Asserting party: the GCP project the organization is bound to.

            - `type: optional "gcp"`

              default: gcp

            - `project_number: string`

          - `Oidc object`

            Asserting party: a customer-registered OIDC federation issuer.

            - `type: optional "oidc"`

              default: oidc

            - `issuer: optional string or null`

              The federation issuer's URL. Null when the presented credential failed verification.

        - `ip_address: optional string or null`

        - `subject: optional string or null`

          The provider's verified identifier for the caller; its form depends on the provider.

        - `user_agent: optional string or null`

      - `AttestedDeviceActor object`

        An attested mobile device authenticated via Apple App Attest.

        - `type: optional "attested_device_actor"`

          default: attested_device_actor

        - `external_client_id: string`

        - `kid_hash: string`

        - `ip_address: optional string or null`

        - `user_agent: optional string or null`

    - `parent_organization_id: string`

      The parent organization that was unenrolled from centralized management.

    - `id: optional string`

      Unique identifier for the activity e.g. 'activity_abcd1234'

    - `created_at: optional string`

      When this activity occurred.

      format: date-time

    - `members: optional array of object`

      The members whose parent-organization roles were revoked at unenrollment.

      - `role: "admin" or "owner" or "unspecified"`

        The parent-organization role held.

        - `"admin"`

        - `"owner"`

        - `"unspecified"`

      - `user_id: string`

        Tagged ID of the member's account.

    - `organization_id: optional string or null`

      Organization ID this activity is associated with

    - `organization_uuid: optional string or null`

      Organization UUID where the activity occurred. Null when the activity is not tied to an organization (for example, login and logout events or calls to the Compliance API).

  - `ParentOrganizationChildAttached object`

    An organization was attached to a parent organization.

    - `type: optional "parent_organization_child_attached"`

      default: parent_organization_child_attached

    - `actor: APIActor or UserActor or UnauthenticatedUserActor or 9 more`

      - `APIActor object`

        - `type: optional "api_actor"`

          default: api_actor

        - `api_key_id: string`

        - `ip_address: string`

        - `user_agent: string`

      - `UserActor object`

        - `type: optional "user_actor"`

          default: user_actor

        - `email_address: string`

          format: email

        - `ip_address: string`

        - `user_agent: string`

        - `user_id: string`

      - `UnauthenticatedUserActor object`

        - `type: optional "unauthenticated_user_actor"`

          default: unauthenticated_user_actor

        - `ip_address: string`

        - `user_agent: string`

        - `unauthenticated_email_address: optional string or null`

          format: email

      - `AnthropicActor object`

        - `type: optional "anthropic_actor"`

          default: anthropic_actor

        - `email_address: optional string or null`

          format: email

      - `SystemActor object`

        Automated background processing performed by Anthropic systems, acting
        without a user or customer credential.

        - `type: optional "system_actor"`

          default: system_actor

        - `service: optional string or null`

          Name of the automated process that performed the action, when known.

      - `AgentActor object`

        An agent acting under its own identity rather than a user's.

        - `type: optional "agent_actor"`

          default: agent_actor

        - `agent_id: string`

          The agent's ID, such as "cagt_01HX...".

      - `AdminAPIKeyActor object`

        - `type: optional "admin_api_key_actor"`

          default: admin_api_key_actor

        - `admin_api_key_id: string`

        - `ip_address: string`

        - `user_agent: string`

      - `ServiceAccountActor object`

        - `type: optional "service_account_actor"`

          default: service_account_actor

        - `ip_address: string`

        - `service_account_id: string`

        - `user_agent: string`

      - `ScimDirectorySyncActor object`

        - `type: optional "scim_directory_sync_actor"`

          default: scim_directory_sync_actor

        - `directory_id: string`

        - `workos_event_id: string`

        - `idp_connection_type: optional string or null`

      - `FederatedIdentityActor object`

        A federated external workload authenticated via a verified OIDC token.

        Carries the verified issuer, subject, and audience claims from the
        presented JWT.

        - `type: optional "federated_identity_actor"`

          default: federated_identity_actor

        - `issuer: string`

        - `subject: string`

        - `audience: optional array of string`

        - `ip_address: optional string or null`

        - `user_agent: optional string or null`

      - `FederatedActor object`

        An external identity asserted by a trusted provider — a cloud-provider
        gateway or a customer-registered federation issuer — acting without an
        Anthropic-provisioned account or service account.

        - `type: optional "federated_actor"`

          default: federated_actor

        - `provider: Aws or Azure or Gcp or Oidc`

          - `Aws object`

            Asserting party: the AWS account the organization is bound to.

            - `type: optional "aws"`

              default: aws

            - `account_id: string`

            - `signed_principal: string`

              The AWS-signed ARN of the IAM principal that requested the token.

          - `Azure object`

            Asserting party: the Azure subscription the organization is bound to.

            - `type: optional "azure"`

              default: azure

            - `subscription_id: string`

          - `Gcp object`

            Asserting party: the GCP project the organization is bound to.

            - `type: optional "gcp"`

              default: gcp

            - `project_number: string`

          - `Oidc object`

            Asserting party: a customer-registered OIDC federation issuer.

            - `type: optional "oidc"`

              default: oidc

            - `issuer: optional string or null`

              The federation issuer's URL. Null when the presented credential failed verification.

        - `ip_address: optional string or null`

        - `subject: optional string or null`

          The provider's verified identifier for the caller; its form depends on the provider.

        - `user_agent: optional string or null`

      - `AttestedDeviceActor object`

        An attested mobile device authenticated via Apple App Attest.

        - `type: optional "attested_device_actor"`

          default: attested_device_actor

        - `external_client_id: string`

        - `kid_hash: string`

        - `ip_address: optional string or null`

        - `user_agent: optional string or null`

    - `attached_organization_uuid: string`

      The UUID of the organization that was attached.

    - `parent_organization_id: string`

      The parent organization that the organization joined, e.g. "parent_org_01HX...".

    - `id: optional string`

      Unique identifier for the activity e.g. 'activity_abcd1234'

    - `created_at: optional string`

      When this activity occurred.

      format: date-time

    - `organization_id: optional string or null`

      Organization ID this activity is associated with

    - `organization_uuid: optional string or null`

      Organization UUID where the activity occurred. Null when the activity is not tied to an organization (for example, login and logout events or calls to the Compliance API).

  - `ParentOrganizationChildDetached object`

    An organization was detached from its parent organization.

    - `type: optional "parent_organization_child_detached"`

      default: parent_organization_child_detached

    - `actor: APIActor or UserActor or UnauthenticatedUserActor or 9 more`

      - `APIActor object`

        - `type: optional "api_actor"`

          default: api_actor

        - `api_key_id: string`

        - `ip_address: string`

        - `user_agent: string`

      - `UserActor object`

        - `type: optional "user_actor"`

          default: user_actor

        - `email_address: string`

          format: email

        - `ip_address: string`

        - `user_agent: string`

        - `user_id: string`

      - `UnauthenticatedUserActor object`

        - `type: optional "unauthenticated_user_actor"`

          default: unauthenticated_user_actor

        - `ip_address: string`

        - `user_agent: string`

        - `unauthenticated_email_address: optional string or null`

          format: email

      - `AnthropicActor object`

        - `type: optional "anthropic_actor"`

          default: anthropic_actor

        - `email_address: optional string or null`

          format: email

      - `SystemActor object`

        Automated background processing performed by Anthropic systems, acting
        without a user or customer credential.

        - `type: optional "system_actor"`

          default: system_actor

        - `service: optional string or null`

          Name of the automated process that performed the action, when known.

      - `AgentActor object`

        An agent acting under its own identity rather than a user's.

        - `type: optional "agent_actor"`

          default: agent_actor

        - `agent_id: string`

          The agent's ID, such as "cagt_01HX...".

      - `AdminAPIKeyActor object`

        - `type: optional "admin_api_key_actor"`

          default: admin_api_key_actor

        - `admin_api_key_id: string`

        - `ip_address: string`

        - `user_agent: string`

      - `ServiceAccountActor object`

        - `type: optional "service_account_actor"`

          default: service_account_actor

        - `ip_address: string`

        - `service_account_id: string`

        - `user_agent: string`

      - `ScimDirectorySyncActor object`

        - `type: optional "scim_directory_sync_actor"`

          default: scim_directory_sync_actor

        - `directory_id: string`

        - `workos_event_id: string`

        - `idp_connection_type: optional string or null`

      - `FederatedIdentityActor object`

        A federated external workload authenticated via a verified OIDC token.

        Carries the verified issuer, subject, and audience claims from the
        presented JWT.

        - `type: optional "federated_identity_actor"`

          default: federated_identity_actor

        - `issuer: string`

        - `subject: string`

        - `audience: optional array of string`

        - `ip_address: optional string or null`

        - `user_agent: optional string or null`

      - `FederatedActor object`

        An external identity asserted by a trusted provider — a cloud-provider
        gateway or a customer-registered federation issuer — acting without an
        Anthropic-provisioned account or service account.

        - `type: optional "federated_actor"`

          default: federated_actor

        - `provider: Aws or Azure or Gcp or Oidc`

          - `Aws object`

            Asserting party: the AWS account the organization is bound to.

            - `type: optional "aws"`

              default: aws

            - `account_id: string`

            - `signed_principal: string`

              The AWS-signed ARN of the IAM principal that requested the token.

          - `Azure object`

            Asserting party: the Azure subscription the organization is bound to.

            - `type: optional "azure"`

              default: azure

            - `subscription_id: string`

          - `Gcp object`

            Asserting party: the GCP project the organization is bound to.

            - `type: optional "gcp"`

              default: gcp

            - `project_number: string`

          - `Oidc object`

            Asserting party: a customer-registered OIDC federation issuer.

            - `type: optional "oidc"`

              default: oidc

            - `issuer: optional string or null`

              The federation issuer's URL. Null when the presented credential failed verification.

        - `ip_address: optional string or null`

        - `subject: optional string or null`

          The provider's verified identifier for the caller; its form depends on the provider.

        - `user_agent: optional string or null`

      - `AttestedDeviceActor object`

        An attested mobile device authenticated via Apple App Attest.

        - `type: optional "attested_device_actor"`

          default: attested_device_actor

        - `external_client_id: string`

        - `kid_hash: string`

        - `ip_address: optional string or null`

        - `user_agent: optional string or null`

    - `parent_organization_id: string`

      The parent organization that the organization left, e.g. "parent_org_01HX...".

    - `id: optional string`

      Unique identifier for the activity e.g. 'activity_abcd1234'

    - `created_at: optional string`

      When this activity occurred.

      format: date-time

    - `detached_organization_uuid: optional string or null`

      The UUID of the organization that was detached. Not set on events recorded before this field existed.

    - `organization_id: optional string or null`

      Organization ID this activity is associated with

    - `organization_uuid: optional string or null`

      Organization UUID where the activity occurred. Null when the activity is not tied to an organization (for example, login and logout events or calls to the Compliance API).

    - `detached_organization_id: string`

      **Deprecated**

      The organization that was detached, e.g. "org_01HX...". Deprecated: use detached_organization_uuid instead.

  - `ParentOrganizationMemberRemoved object`

    A parent-organization admin role was removed from a user.

    - `type: optional "parent_organization_member_removed"`

      default: parent_organization_member_removed

    - `actor: APIActor or UserActor or UnauthenticatedUserActor or 9 more`

      - `APIActor object`

        - `type: optional "api_actor"`

          default: api_actor

        - `api_key_id: string`

        - `ip_address: string`

        - `user_agent: string`

      - `UserActor object`

        - `type: optional "user_actor"`

          default: user_actor

        - `email_address: string`

          format: email

        - `ip_address: string`

        - `user_agent: string`

        - `user_id: string`

      - `UnauthenticatedUserActor object`

        - `type: optional "unauthenticated_user_actor"`

          default: unauthenticated_user_actor

        - `ip_address: string`

        - `user_agent: string`

        - `unauthenticated_email_address: optional string or null`

          format: email

      - `AnthropicActor object`

        - `type: optional "anthropic_actor"`

          default: anthropic_actor

        - `email_address: optional string or null`

          format: email

      - `SystemActor object`

        Automated background processing performed by Anthropic systems, acting
        without a user or customer credential.

        - `type: optional "system_actor"`

          default: system_actor

        - `service: optional string or null`

          Name of the automated process that performed the action, when known.

      - `AgentActor object`

        An agent acting under its own identity rather than a user's.

        - `type: optional "agent_actor"`

          default: agent_actor

        - `agent_id: string`

          The agent's ID, such as "cagt_01HX...".

      - `AdminAPIKeyActor object`

        - `type: optional "admin_api_key_actor"`

          default: admin_api_key_actor

        - `admin_api_key_id: string`

        - `ip_address: string`

        - `user_agent: string`

      - `ServiceAccountActor object`

        - `type: optional "service_account_actor"`

          default: service_account_actor

        - `ip_address: string`

        - `service_account_id: string`

        - `user_agent: string`

      - `ScimDirectorySyncActor object`

        - `type: optional "scim_directory_sync_actor"`

          default: scim_directory_sync_actor

        - `directory_id: string`

        - `workos_event_id: string`

        - `idp_connection_type: optional string or null`

      - `FederatedIdentityActor object`

        A federated external workload authenticated via a verified OIDC token.

        Carries the verified issuer, subject, and audience claims from the
        presented JWT.

        - `type: optional "federated_identity_actor"`

          default: federated_identity_actor

        - `issuer: string`

        - `subject: string`

        - `audience: optional array of string`

        - `ip_address: optional string or null`

        - `user_agent: optional string or null`

      - `FederatedActor object`

        An external identity asserted by a trusted provider — a cloud-provider
        gateway or a customer-registered federation issuer — acting without an
        Anthropic-provisioned account or service account.

        - `type: optional "federated_actor"`

          default: federated_actor

        - `provider: Aws or Azure or Gcp or Oidc`

          - `Aws object`

            Asserting party: the AWS account the organization is bound to.

            - `type: optional "aws"`

              default: aws

            - `account_id: string`

            - `signed_principal: string`

              The AWS-signed ARN of the IAM principal that requested the token.

          - `Azure object`

            Asserting party: the Azure subscription the organization is bound to.

            - `type: optional "azure"`

              default: azure

            - `subscription_id: string`

          - `Gcp object`

            Asserting party: the GCP project the organization is bound to.

            - `type: optional "gcp"`

              default: gcp

            - `project_number: string`

          - `Oidc object`

            Asserting party: a customer-registered OIDC federation issuer.

            - `type: optional "oidc"`

              default: oidc

            - `issuer: optional string or null`

              The federation issuer's URL. Null when the presented credential failed verification.

        - `ip_address: optional string or null`

        - `subject: optional string or null`

          The provider's verified identifier for the caller; its form depends on the provider.

        - `user_agent: optional string or null`

      - `AttestedDeviceActor object`

        An attested mobile device authenticated via Apple App Attest.

        - `type: optional "attested_device_actor"`

          default: attested_device_actor

        - `external_client_id: string`

        - `kid_hash: string`

        - `ip_address: optional string or null`

        - `user_agent: optional string or null`

    - `parent_organization_id: string`

      The parent organization whose admin roster was changed.

    - `role: string`

      The role the user held on the parent organization at the time of removal.

    - `user_id: string`

      The user whose parent-organization admin role was removed.

    - `id: optional string`

      Unique identifier for the activity e.g. 'activity_abcd1234'

    - `created_at: optional string`

      When this activity occurred.

      format: date-time

    - `organization_id: optional string or null`

      Organization ID this activity is associated with

    - `organization_uuid: optional string or null`

      Organization UUID where the activity occurred. Null when the activity is not tied to an organization (for example, login and logout events or calls to the Compliance API).

  - `ParentOrganizationMemberUpdated object`

    A parent-organization admin role was granted or changed for a user.

    - `type: optional "parent_organization_member_updated"`

      default: parent_organization_member_updated

    - `action: "added" or "role_changed" or "unspecified"`

      Whether the user was newly granted the role or had an existing role changed.

      - `"added"`

      - `"role_changed"`

      - `"unspecified"`

    - `actor: APIActor or UserActor or UnauthenticatedUserActor or 9 more`

      - `APIActor object`

        - `type: optional "api_actor"`

          default: api_actor

        - `api_key_id: string`

        - `ip_address: string`

        - `user_agent: string`

      - `UserActor object`

        - `type: optional "user_actor"`

          default: user_actor

        - `email_address: string`

          format: email

        - `ip_address: string`

        - `user_agent: string`

        - `user_id: string`

      - `UnauthenticatedUserActor object`

        - `type: optional "unauthenticated_user_actor"`

          default: unauthenticated_user_actor

        - `ip_address: string`

        - `user_agent: string`

        - `unauthenticated_email_address: optional string or null`

          format: email

      - `AnthropicActor object`

        - `type: optional "anthropic_actor"`

          default: anthropic_actor

        - `email_address: optional string or null`

          format: email

      - `SystemActor object`

        Automated background processing performed by Anthropic systems, acting
        without a user or customer credential.

        - `type: optional "system_actor"`

          default: system_actor

        - `service: optional string or null`

          Name of the automated process that performed the action, when known.

      - `AgentActor object`

        An agent acting under its own identity rather than a user's.

        - `type: optional "agent_actor"`

          default: agent_actor

        - `agent_id: string`

          The agent's ID, such as "cagt_01HX...".

      - `AdminAPIKeyActor object`

        - `type: optional "admin_api_key_actor"`

          default: admin_api_key_actor

        - `admin_api_key_id: string`

        - `ip_address: string`

        - `user_agent: string`

      - `ServiceAccountActor object`

        - `type: optional "service_account_actor"`

          default: service_account_actor

        - `ip_address: string`

        - `service_account_id: string`

        - `user_agent: string`

      - `ScimDirectorySyncActor object`

        - `type: optional "scim_directory_sync_actor"`

          default: scim_directory_sync_actor

        - `directory_id: string`

        - `workos_event_id: string`

        - `idp_connection_type: optional string or null`

      - `FederatedIdentityActor object`

        A federated external workload authenticated via a verified OIDC token.

        Carries the verified issuer, subject, and audience claims from the
        presented JWT.

        - `type: optional "federated_identity_actor"`

          default: federated_identity_actor

        - `issuer: string`

        - `subject: string`

        - `audience: optional array of string`

        - `ip_address: optional string or null`

        - `user_agent: optional string or null`

      - `FederatedActor object`

        An external identity asserted by a trusted provider — a cloud-provider
        gateway or a customer-registered federation issuer — acting without an
        Anthropic-provisioned account or service account.

        - `type: optional "federated_actor"`

          default: federated_actor

        - `provider: Aws or Azure or Gcp or Oidc`

          - `Aws object`

            Asserting party: the AWS account the organization is bound to.

            - `type: optional "aws"`

              default: aws

            - `account_id: string`

            - `signed_principal: string`

              The AWS-signed ARN of the IAM principal that requested the token.

          - `Azure object`

            Asserting party: the Azure subscription the organization is bound to.

            - `type: optional "azure"`

              default: azure

            - `subscription_id: string`

          - `Gcp object`

            Asserting party: the GCP project the organization is bound to.

            - `type: optional "gcp"`

              default: gcp

            - `project_number: string`

          - `Oidc object`

            Asserting party: a customer-registered OIDC federation issuer.

            - `type: optional "oidc"`

              default: oidc

            - `issuer: optional string or null`

              The federation issuer's URL. Null when the presented credential failed verification.

        - `ip_address: optional string or null`

        - `subject: optional string or null`

          The provider's verified identifier for the caller; its form depends on the provider.

        - `user_agent: optional string or null`

      - `AttestedDeviceActor object`

        An attested mobile device authenticated via Apple App Attest.

        - `type: optional "attested_device_actor"`

          default: attested_device_actor

        - `external_client_id: string`

        - `kid_hash: string`

        - `ip_address: optional string or null`

        - `user_agent: optional string or null`

    - `parent_organization_id: string`

      The parent organization whose admin roster was changed.

    - `role: string`

      The role the user now holds on the parent organization.

    - `user_id: string`

      The user whose parent-organization admin role was set.

    - `id: optional string`

      Unique identifier for the activity e.g. 'activity_abcd1234'

    - `created_at: optional string`

      When this activity occurred.

      format: date-time

    - `organization_id: optional string or null`

      Organization ID this activity is associated with

    - `organization_uuid: optional string or null`

      Organization UUID where the activity occurred. Null when the activity is not tied to an organization (for example, login and logout events or calls to the Compliance API).

  - `ParentOrganizationSettingsUpdated object`

    Parent organization settings were updated.

    - `type: optional "parent_organization_settings_updated"`

      default: parent_organization_settings_updated

    - `actor: APIActor or UserActor or UnauthenticatedUserActor or 9 more`

      - `APIActor object`

        - `type: optional "api_actor"`

          default: api_actor

        - `api_key_id: string`

        - `ip_address: string`

        - `user_agent: string`

      - `UserActor object`

        - `type: optional "user_actor"`

          default: user_actor

        - `email_address: string`

          format: email

        - `ip_address: string`

        - `user_agent: string`

        - `user_id: string`

      - `UnauthenticatedUserActor object`

        - `type: optional "unauthenticated_user_actor"`

          default: unauthenticated_user_actor

        - `ip_address: string`

        - `user_agent: string`

        - `unauthenticated_email_address: optional string or null`

          format: email

      - `AnthropicActor object`

        - `type: optional "anthropic_actor"`

          default: anthropic_actor

        - `email_address: optional string or null`

          format: email

      - `SystemActor object`

        Automated background processing performed by Anthropic systems, acting
        without a user or customer credential.

        - `type: optional "system_actor"`

          default: system_actor

        - `service: optional string or null`

          Name of the automated process that performed the action, when known.

      - `AgentActor object`

        An agent acting under its own identity rather than a user's.

        - `type: optional "agent_actor"`

          default: agent_actor

        - `agent_id: string`

          The agent's ID, such as "cagt_01HX...".

      - `AdminAPIKeyActor object`

        - `type: optional "admin_api_key_actor"`

          default: admin_api_key_actor

        - `admin_api_key_id: string`

        - `ip_address: string`

        - `user_agent: string`

      - `ServiceAccountActor object`

        - `type: optional "service_account_actor"`

          default: service_account_actor

        - `ip_address: string`

        - `service_account_id: string`

        - `user_agent: string`

      - `ScimDirectorySyncActor object`

        - `type: optional "scim_directory_sync_actor"`

          default: scim_directory_sync_actor

        - `directory_id: string`

        - `workos_event_id: string`

        - `idp_connection_type: optional string or null`

      - `FederatedIdentityActor object`

        A federated external workload authenticated via a verified OIDC token.

        Carries the verified issuer, subject, and audience claims from the
        presented JWT.

        - `type: optional "federated_identity_actor"`

          default: federated_identity_actor

        - `issuer: string`

        - `subject: string`

        - `audience: optional array of string`

        - `ip_address: optional string or null`

        - `user_agent: optional string or null`

      - `FederatedActor object`

        An external identity asserted by a trusted provider — a cloud-provider
        gateway or a customer-registered federation issuer — acting without an
        Anthropic-provisioned account or service account.

        - `type: optional "federated_actor"`

          default: federated_actor

        - `provider: Aws or Azure or Gcp or Oidc`

          - `Aws object`

            Asserting party: the AWS account the organization is bound to.

            - `type: optional "aws"`

              default: aws

            - `account_id: string`

            - `signed_principal: string`

              The AWS-signed ARN of the IAM principal that requested the token.

          - `Azure object`

            Asserting party: the Azure subscription the organization is bound to.

            - `type: optional "azure"`

              default: azure

            - `subscription_id: string`

          - `Gcp object`

            Asserting party: the GCP project the organization is bound to.

            - `type: optional "gcp"`

              default: gcp

            - `project_number: string`

          - `Oidc object`

            Asserting party: a customer-registered OIDC federation issuer.

            - `type: optional "oidc"`

              default: oidc

            - `issuer: optional string or null`

              The federation issuer's URL. Null when the presented credential failed verification.

        - `ip_address: optional string or null`

        - `subject: optional string or null`

          The provider's verified identifier for the caller; its form depends on the provider.

        - `user_agent: optional string or null`

      - `AttestedDeviceActor object`

        An attested mobile device authenticated via Apple App Attest.

        - `type: optional "attested_device_actor"`

          default: attested_device_actor

        - `external_client_id: string`

        - `kid_hash: string`

        - `ip_address: optional string or null`

        - `user_agent: optional string or null`

    - `parent_organization_id: string`

      The parent organization whose settings were updated.

    - `updates: array of Name or ClaudeForIntuneBrowserSSOEnabled or MicrosoftLoginDomains or ComplianceKeysDisabled`

      The setting changes applied in this update.

      - `Name object`

        The parent organization name setting was changed.

        - `type: optional "name"`

          default: name

        - `current_value: string`

          Setting value immediately after this change

        - `previous_value: string`

          Setting value immediately before this change

      - `ClaudeForIntuneBrowserSSOEnabled object`

        The parent organization setting that turns on browser single sign-on for Claude for Intune, for all of its organizations, was changed.

        - `type: optional "claude_for_intune_browser_sso_enabled"`

          default: claude_for_intune_browser_sso_enabled

        - `current_value: optional boolean or null`

          Whether the setting was on immediately after this change

        - `previous_value: optional boolean or null`

          Whether the setting was on immediately before this change

      - `MicrosoftLoginDomains object`

        The list of the parent organization's verified email domains for which Microsoft sign-in is enabled was changed.

        - `type: optional "microsoft_login_domains"`

          default: microsoft_login_domains

        - `current_value: optional array of string`

          The domains immediately after this change

        - `previous_value: optional array of string`

          The domains immediately before this change

      - `ComplianceKeysDisabled object`

        The parent organization setting that stops its owners and admins from creating API keys with compliance access was changed. Existing keys and the keys of its organizations aren't affected.

        - `type: optional "compliance_keys_disabled"`

          default: compliance_keys_disabled

        - `current_value: optional boolean or null`

          Whether the setting was on immediately after this change

        - `previous_value: optional boolean or null`

          Whether the setting was on immediately before this change

    - `id: optional string`

      Unique identifier for the activity e.g. 'activity_abcd1234'

    - `created_at: optional string`

      When this activity occurred.

      format: date-time

    - `organization_id: optional string or null`

      Organization ID this activity is associated with

    - `organization_uuid: optional string or null`

      Organization UUID where the activity occurred. Null when the activity is not tied to an organization (for example, login and logout events or calls to the Compliance API).

  - `PaymentMethodRemoved object`

    A saved payment method was removed from the organization.

    - `type: optional "payment_method_removed"`

      default: payment_method_removed

    - `actor: APIActor or UserActor or UnauthenticatedUserActor or 9 more`

      - `APIActor object`

        - `type: optional "api_actor"`

          default: api_actor

        - `api_key_id: string`

        - `ip_address: string`

        - `user_agent: string`

      - `UserActor object`

        - `type: optional "user_actor"`

          default: user_actor

        - `email_address: string`

          format: email

        - `ip_address: string`

        - `user_agent: string`

        - `user_id: string`

      - `UnauthenticatedUserActor object`

        - `type: optional "unauthenticated_user_actor"`

          default: unauthenticated_user_actor

        - `ip_address: string`

        - `user_agent: string`

        - `unauthenticated_email_address: optional string or null`

          format: email

      - `AnthropicActor object`

        - `type: optional "anthropic_actor"`

          default: anthropic_actor

        - `email_address: optional string or null`

          format: email

      - `SystemActor object`

        Automated background processing performed by Anthropic systems, acting
        without a user or customer credential.

        - `type: optional "system_actor"`

          default: system_actor

        - `service: optional string or null`

          Name of the automated process that performed the action, when known.

      - `AgentActor object`

        An agent acting under its own identity rather than a user's.

        - `type: optional "agent_actor"`

          default: agent_actor

        - `agent_id: string`

          The agent's ID, such as "cagt_01HX...".

      - `AdminAPIKeyActor object`

        - `type: optional "admin_api_key_actor"`

          default: admin_api_key_actor

        - `admin_api_key_id: string`

        - `ip_address: string`

        - `user_agent: string`

      - `ServiceAccountActor object`

        - `type: optional "service_account_actor"`

          default: service_account_actor

        - `ip_address: string`

        - `service_account_id: string`

        - `user_agent: string`

      - `ScimDirectorySyncActor object`

        - `type: optional "scim_directory_sync_actor"`

          default: scim_directory_sync_actor

        - `directory_id: string`

        - `workos_event_id: string`

        - `idp_connection_type: optional string or null`

      - `FederatedIdentityActor object`

        A federated external workload authenticated via a verified OIDC token.

        Carries the verified issuer, subject, and audience claims from the
        presented JWT.

        - `type: optional "federated_identity_actor"`

          default: federated_identity_actor

        - `issuer: string`

        - `subject: string`

        - `audience: optional array of string`

        - `ip_address: optional string or null`

        - `user_agent: optional string or null`

      - `FederatedActor object`

        An external identity asserted by a trusted provider — a cloud-provider
        gateway or a customer-registered federation issuer — acting without an
        Anthropic-provisioned account or service account.

        - `type: optional "federated_actor"`

          default: federated_actor

        - `provider: Aws or Azure or Gcp or Oidc`

          - `Aws object`

            Asserting party: the AWS account the organization is bound to.

            - `type: optional "aws"`

              default: aws

            - `account_id: string`

            - `signed_principal: string`

              The AWS-signed ARN of the IAM principal that requested the token.

          - `Azure object`

            Asserting party: the Azure subscription the organization is bound to.

            - `type: optional "azure"`

              default: azure

            - `subscription_id: string`

          - `Gcp object`

            Asserting party: the GCP project the organization is bound to.

            - `type: optional "gcp"`

              default: gcp

            - `project_number: string`

          - `Oidc object`

            Asserting party: a customer-registered OIDC federation issuer.

            - `type: optional "oidc"`

              default: oidc

            - `issuer: optional string or null`

              The federation issuer's URL. Null when the presented credential failed verification.

        - `ip_address: optional string or null`

        - `subject: optional string or null`

          The provider's verified identifier for the caller; its form depends on the provider.

        - `user_agent: optional string or null`

      - `AttestedDeviceActor object`

        An attested mobile device authenticated via Apple App Attest.

        - `type: optional "attested_device_actor"`

          default: attested_device_actor

        - `external_client_id: string`

        - `kid_hash: string`

        - `ip_address: optional string or null`

        - `user_agent: optional string or null`

    - `id: optional string`

      Unique identifier for the activity e.g. 'activity_abcd1234'

    - `created_at: optional string`

      When this activity occurred.

      format: date-time

    - `organization_id: optional string or null`

      Organization ID this activity is associated with

    - `organization_uuid: optional string or null`

      Organization UUID where the activity occurred. Null when the activity is not tied to an organization (for example, login and logout events or calls to the Compliance API).

  - `PaymentMethodUpdated object`

    The organization's default payment method was updated.

    - `type: optional "payment_method_updated"`

      default: payment_method_updated

    - `actor: APIActor or UserActor or UnauthenticatedUserActor or 9 more`

      - `APIActor object`

        - `type: optional "api_actor"`

          default: api_actor

        - `api_key_id: string`

        - `ip_address: string`

        - `user_agent: string`

      - `UserActor object`

        - `type: optional "user_actor"`

          default: user_actor

        - `email_address: string`

          format: email

        - `ip_address: string`

        - `user_agent: string`

        - `user_id: string`

      - `UnauthenticatedUserActor object`

        - `type: optional "unauthenticated_user_actor"`

          default: unauthenticated_user_actor

        - `ip_address: string`

        - `user_agent: string`

        - `unauthenticated_email_address: optional string or null`

          format: email

      - `AnthropicActor object`

        - `type: optional "anthropic_actor"`

          default: anthropic_actor

        - `email_address: optional string or null`

          format: email

      - `SystemActor object`

        Automated background processing performed by Anthropic systems, acting
        without a user or customer credential.

        - `type: optional "system_actor"`

          default: system_actor

        - `service: optional string or null`

          Name of the automated process that performed the action, when known.

      - `AgentActor object`

        An agent acting under its own identity rather than a user's.

        - `type: optional "agent_actor"`

          default: agent_actor

        - `agent_id: string`

          The agent's ID, such as "cagt_01HX...".

      - `AdminAPIKeyActor object`

        - `type: optional "admin_api_key_actor"`

          default: admin_api_key_actor

        - `admin_api_key_id: string`

        - `ip_address: string`

        - `user_agent: string`

      - `ServiceAccountActor object`

        - `type: optional "service_account_actor"`

          default: service_account_actor

        - `ip_address: string`

        - `service_account_id: string`

        - `user_agent: string`

      - `ScimDirectorySyncActor object`

        - `type: optional "scim_directory_sync_actor"`

          default: scim_directory_sync_actor

        - `directory_id: string`

        - `workos_event_id: string`

        - `idp_connection_type: optional string or null`

      - `FederatedIdentityActor object`

        A federated external workload authenticated via a verified OIDC token.

        Carries the verified issuer, subject, and audience claims from the
        presented JWT.

        - `type: optional "federated_identity_actor"`

          default: federated_identity_actor

        - `issuer: string`

        - `subject: string`

        - `audience: optional array of string`

        - `ip_address: optional string or null`

        - `user_agent: optional string or null`

      - `FederatedActor object`

        An external identity asserted by a trusted provider — a cloud-provider
        gateway or a customer-registered federation issuer — acting without an
        Anthropic-provisioned account or service account.

        - `type: optional "federated_actor"`

          default: federated_actor

        - `provider: Aws or Azure or Gcp or Oidc`

          - `Aws object`

            Asserting party: the AWS account the organization is bound to.

            - `type: optional "aws"`

              default: aws

            - `account_id: string`

            - `signed_principal: string`

              The AWS-signed ARN of the IAM principal that requested the token.

          - `Azure object`

            Asserting party: the Azure subscription the organization is bound to.

            - `type: optional "azure"`

              default: azure

            - `subscription_id: string`

          - `Gcp object`

            Asserting party: the GCP project the organization is bound to.

            - `type: optional "gcp"`

              default: gcp

            - `project_number: string`

          - `Oidc object`

            Asserting party: a customer-registered OIDC federation issuer.

            - `type: optional "oidc"`

              default: oidc

            - `issuer: optional string or null`

              The federation issuer's URL. Null when the presented credential failed verification.

        - `ip_address: optional string or null`

        - `subject: optional string or null`

          The provider's verified identifier for the caller; its form depends on the provider.

        - `user_agent: optional string or null`

      - `AttestedDeviceActor object`

        An attested mobile device authenticated via Apple App Attest.

        - `type: optional "attested_device_actor"`

          default: attested_device_actor

        - `external_client_id: string`

        - `kid_hash: string`

        - `ip_address: optional string or null`

        - `user_agent: optional string or null`

    - `id: optional string`

      Unique identifier for the activity e.g. 'activity_abcd1234'

    - `created_at: optional string`

      When this activity occurred.

      format: date-time

    - `organization_id: optional string or null`

      Organization ID this activity is associated with

    - `organization_uuid: optional string or null`

      Organization UUID where the activity occurred. Null when the activity is not tied to an organization (for example, login and logout events or calls to the Compliance API).

  - `PendingShareCreated object`

    A pending share of a project or skill was created for an email address that is not yet an organization member.

    - `type: optional "pending_share_created"`

      default: pending_share_created

    - `actor: APIActor or UserActor or UnauthenticatedUserActor or 9 more`

      - `APIActor object`

        - `type: optional "api_actor"`

          default: api_actor

        - `api_key_id: string`

        - `ip_address: string`

        - `user_agent: string`

      - `UserActor object`

        - `type: optional "user_actor"`

          default: user_actor

        - `email_address: string`

          format: email

        - `ip_address: string`

        - `user_agent: string`

        - `user_id: string`

      - `UnauthenticatedUserActor object`

        - `type: optional "unauthenticated_user_actor"`

          default: unauthenticated_user_actor

        - `ip_address: string`

        - `user_agent: string`

        - `unauthenticated_email_address: optional string or null`

          format: email

      - `AnthropicActor object`

        - `type: optional "anthropic_actor"`

          default: anthropic_actor

        - `email_address: optional string or null`

          format: email

      - `SystemActor object`

        Automated background processing performed by Anthropic systems, acting
        without a user or customer credential.

        - `type: optional "system_actor"`

          default: system_actor

        - `service: optional string or null`

          Name of the automated process that performed the action, when known.

      - `AgentActor object`

        An agent acting under its own identity rather than a user's.

        - `type: optional "agent_actor"`

          default: agent_actor

        - `agent_id: string`

          The agent's ID, such as "cagt_01HX...".

      - `AdminAPIKeyActor object`

        - `type: optional "admin_api_key_actor"`

          default: admin_api_key_actor

        - `admin_api_key_id: string`

        - `ip_address: string`

        - `user_agent: string`

      - `ServiceAccountActor object`

        - `type: optional "service_account_actor"`

          default: service_account_actor

        - `ip_address: string`

        - `service_account_id: string`

        - `user_agent: string`

      - `ScimDirectorySyncActor object`

        - `type: optional "scim_directory_sync_actor"`

          default: scim_directory_sync_actor

        - `directory_id: string`

        - `workos_event_id: string`

        - `idp_connection_type: optional string or null`

      - `FederatedIdentityActor object`

        A federated external workload authenticated via a verified OIDC token.

        Carries the verified issuer, subject, and audience claims from the
        presented JWT.

        - `type: optional "federated_identity_actor"`

          default: federated_identity_actor

        - `issuer: string`

        - `subject: string`

        - `audience: optional array of string`

        - `ip_address: optional string or null`

        - `user_agent: optional string or null`

      - `FederatedActor object`

        An external identity asserted by a trusted provider — a cloud-provider
        gateway or a customer-registered federation issuer — acting without an
        Anthropic-provisioned account or service account.

        - `type: optional "federated_actor"`

          default: federated_actor

        - `provider: Aws or Azure or Gcp or Oidc`

          - `Aws object`

            Asserting party: the AWS account the organization is bound to.

            - `type: optional "aws"`

              default: aws

            - `account_id: string`

            - `signed_principal: string`

              The AWS-signed ARN of the IAM principal that requested the token.

          - `Azure object`

            Asserting party: the Azure subscription the organization is bound to.

            - `type: optional "azure"`

              default: azure

            - `subscription_id: string`

          - `Gcp object`

            Asserting party: the GCP project the organization is bound to.

            - `type: optional "gcp"`

              default: gcp

            - `project_number: string`

          - `Oidc object`

            Asserting party: a customer-registered OIDC federation issuer.

            - `type: optional "oidc"`

              default: oidc

            - `issuer: optional string or null`

              The federation issuer's URL. Null when the presented credential failed verification.

        - `ip_address: optional string or null`

        - `subject: optional string or null`

          The provider's verified identifier for the caller; its form depends on the provider.

        - `user_agent: optional string or null`

      - `AttestedDeviceActor object`

        An attested mobile device authenticated via Apple App Attest.

        - `type: optional "attested_device_actor"`

          default: attested_device_actor

        - `external_client_id: string`

        - `kid_hash: string`

        - `ip_address: optional string or null`

        - `user_agent: optional string or null`

    - `invitee_email: string`

      Email address the share was created for.

    - `resource_id: string`

      Tagged ID of the resource being shared.

    - `resource_type: string`

      The type of resource being shared.

    - `role: string`

      The role that will be granted when the invitee joins the organization.

    - `id: optional string`

      Unique identifier for the activity e.g. 'activity_abcd1234'

    - `created_at: optional string`

      When this activity occurred.

      format: date-time

    - `organization_id: optional string or null`

      Organization ID this activity is associated with

    - `organization_uuid: optional string or null`

      Organization UUID where the activity occurred. Null when the activity is not tied to an organization (for example, login and logout events or calls to the Compliance API).

  - `PendingShareRevoked object`

    A pending share of a project or skill was revoked before the invitee joined the organization.

    - `type: optional "pending_share_revoked"`

      default: pending_share_revoked

    - `actor: APIActor or UserActor or UnauthenticatedUserActor or 9 more`

      - `APIActor object`

        - `type: optional "api_actor"`

          default: api_actor

        - `api_key_id: string`

        - `ip_address: string`

        - `user_agent: string`

      - `UserActor object`

        - `type: optional "user_actor"`

          default: user_actor

        - `email_address: string`

          format: email

        - `ip_address: string`

        - `user_agent: string`

        - `user_id: string`

      - `UnauthenticatedUserActor object`

        - `type: optional "unauthenticated_user_actor"`

          default: unauthenticated_user_actor

        - `ip_address: string`

        - `user_agent: string`

        - `unauthenticated_email_address: optional string or null`

          format: email

      - `AnthropicActor object`

        - `type: optional "anthropic_actor"`

          default: anthropic_actor

        - `email_address: optional string or null`

          format: email

      - `SystemActor object`

        Automated background processing performed by Anthropic systems, acting
        without a user or customer credential.

        - `type: optional "system_actor"`

          default: system_actor

        - `service: optional string or null`

          Name of the automated process that performed the action, when known.

      - `AgentActor object`

        An agent acting under its own identity rather than a user's.

        - `type: optional "agent_actor"`

          default: agent_actor

        - `agent_id: string`

          The agent's ID, such as "cagt_01HX...".

      - `AdminAPIKeyActor object`

        - `type: optional "admin_api_key_actor"`

          default: admin_api_key_actor

        - `admin_api_key_id: string`

        - `ip_address: string`

        - `user_agent: string`

      - `ServiceAccountActor object`

        - `type: optional "service_account_actor"`

          default: service_account_actor

        - `ip_address: string`

        - `service_account_id: string`

        - `user_agent: string`

      - `ScimDirectorySyncActor object`

        - `type: optional "scim_directory_sync_actor"`

          default: scim_directory_sync_actor

        - `directory_id: string`

        - `workos_event_id: string`

        - `idp_connection_type: optional string or null`

      - `FederatedIdentityActor object`

        A federated external workload authenticated via a verified OIDC token.

        Carries the verified issuer, subject, and audience claims from the
        presented JWT.

        - `type: optional "federated_identity_actor"`

          default: federated_identity_actor

        - `issuer: string`

        - `subject: string`

        - `audience: optional array of string`

        - `ip_address: optional string or null`

        - `user_agent: optional string or null`

      - `FederatedActor object`

        An external identity asserted by a trusted provider — a cloud-provider
        gateway or a customer-registered federation issuer — acting without an
        Anthropic-provisioned account or service account.

        - `type: optional "federated_actor"`

          default: federated_actor

        - `provider: Aws or Azure or Gcp or Oidc`

          - `Aws object`

            Asserting party: the AWS account the organization is bound to.

            - `type: optional "aws"`

              default: aws

            - `account_id: string`

            - `signed_principal: string`

              The AWS-signed ARN of the IAM principal that requested the token.

          - `Azure object`

            Asserting party: the Azure subscription the organization is bound to.

            - `type: optional "azure"`

              default: azure

            - `subscription_id: string`

          - `Gcp object`

            Asserting party: the GCP project the organization is bound to.

            - `type: optional "gcp"`

              default: gcp

            - `project_number: string`

          - `Oidc object`

            Asserting party: a customer-registered OIDC federation issuer.

            - `type: optional "oidc"`

              default: oidc

            - `issuer: optional string or null`

              The federation issuer's URL. Null when the presented credential failed verification.

        - `ip_address: optional string or null`

        - `subject: optional string or null`

          The provider's verified identifier for the caller; its form depends on the provider.

        - `user_agent: optional string or null`

      - `AttestedDeviceActor object`

        An attested mobile device authenticated via Apple App Attest.

        - `type: optional "attested_device_actor"`

          default: attested_device_actor

        - `external_client_id: string`

        - `kid_hash: string`

        - `ip_address: optional string or null`

        - `user_agent: optional string or null`

    - `invitee_email: string`

      Email address the share had been created for.

    - `resource_id: string`

      Tagged ID of the resource that was shared.

    - `resource_type: string`

      The type of resource that was shared.

    - `id: optional string`

      Unique identifier for the activity e.g. 'activity_abcd1234'

    - `created_at: optional string`

      When this activity occurred.

      format: date-time

    - `organization_id: optional string or null`

      Organization ID this activity is associated with

    - `organization_uuid: optional string or null`

      Organization UUID where the activity occurred. Null when the activity is not tied to an organization (for example, login and logout events or calls to the Compliance API).

  - `PhoneCodeSent object`

    User requested a phone verification code.

    - `type: optional "phone_code_sent"`

      default: phone_code_sent

    - `actor: APIActor or UserActor or UnauthenticatedUserActor or 9 more`

      - `APIActor object`

        - `type: optional "api_actor"`

          default: api_actor

        - `api_key_id: string`

        - `ip_address: string`

        - `user_agent: string`

      - `UserActor object`

        - `type: optional "user_actor"`

          default: user_actor

        - `email_address: string`

          format: email

        - `ip_address: string`

        - `user_agent: string`

        - `user_id: string`

      - `UnauthenticatedUserActor object`

        - `type: optional "unauthenticated_user_actor"`

          default: unauthenticated_user_actor

        - `ip_address: string`

        - `user_agent: string`

        - `unauthenticated_email_address: optional string or null`

          format: email

      - `AnthropicActor object`

        - `type: optional "anthropic_actor"`

          default: anthropic_actor

        - `email_address: optional string or null`

          format: email

      - `SystemActor object`

        Automated background processing performed by Anthropic systems, acting
        without a user or customer credential.

        - `type: optional "system_actor"`

          default: system_actor

        - `service: optional string or null`

          Name of the automated process that performed the action, when known.

      - `AgentActor object`

        An agent acting under its own identity rather than a user's.

        - `type: optional "agent_actor"`

          default: agent_actor

        - `agent_id: string`

          The agent's ID, such as "cagt_01HX...".

      - `AdminAPIKeyActor object`

        - `type: optional "admin_api_key_actor"`

          default: admin_api_key_actor

        - `admin_api_key_id: string`

        - `ip_address: string`

        - `user_agent: string`

      - `ServiceAccountActor object`

        - `type: optional "service_account_actor"`

          default: service_account_actor

        - `ip_address: string`

        - `service_account_id: string`

        - `user_agent: string`

      - `ScimDirectorySyncActor object`

        - `type: optional "scim_directory_sync_actor"`

          default: scim_directory_sync_actor

        - `directory_id: string`

        - `workos_event_id: string`

        - `idp_connection_type: optional string or null`

      - `FederatedIdentityActor object`

        A federated external workload authenticated via a verified OIDC token.

        Carries the verified issuer, subject, and audience claims from the
        presented JWT.

        - `type: optional "federated_identity_actor"`

          default: federated_identity_actor

        - `issuer: string`

        - `subject: string`

        - `audience: optional array of string`

        - `ip_address: optional string or null`

        - `user_agent: optional string or null`

      - `FederatedActor object`

        An external identity asserted by a trusted provider — a cloud-provider
        gateway or a customer-registered federation issuer — acting without an
        Anthropic-provisioned account or service account.

        - `type: optional "federated_actor"`

          default: federated_actor

        - `provider: Aws or Azure or Gcp or Oidc`

          - `Aws object`

            Asserting party: the AWS account the organization is bound to.

            - `type: optional "aws"`

              default: aws

            - `account_id: string`

            - `signed_principal: string`

              The AWS-signed ARN of the IAM principal that requested the token.

          - `Azure object`

            Asserting party: the Azure subscription the organization is bound to.

            - `type: optional "azure"`

              default: azure

            - `subscription_id: string`

          - `Gcp object`

            Asserting party: the GCP project the organization is bound to.

            - `type: optional "gcp"`

              default: gcp

            - `project_number: string`

          - `Oidc object`

            Asserting party: a customer-registered OIDC federation issuer.

            - `type: optional "oidc"`

              default: oidc

            - `issuer: optional string or null`

              The federation issuer's URL. Null when the presented credential failed verification.

        - `ip_address: optional string or null`

        - `subject: optional string or null`

          The provider's verified identifier for the caller; its form depends on the provider.

        - `user_agent: optional string or null`

      - `AttestedDeviceActor object`

        An attested mobile device authenticated via Apple App Attest.

        - `type: optional "attested_device_actor"`

          default: attested_device_actor

        - `external_client_id: string`

        - `kid_hash: string`

        - `ip_address: optional string or null`

        - `user_agent: optional string or null`

    - `id: optional string`

      Unique identifier for the activity e.g. 'activity_abcd1234'

    - `created_at: optional string`

      When this activity occurred.

      format: date-time

    - `organization_id: optional string or null`

      Organization ID this activity is associated with

    - `organization_uuid: optional string or null`

      Organization UUID where the activity occurred. Null when the activity is not tied to an organization (for example, login and logout events or calls to the Compliance API).

  - `PhoneCodeVerified object`

    User successfully verified their phone code.

    - `type: optional "phone_code_verified"`

      default: phone_code_verified

    - `actor: APIActor or UserActor or UnauthenticatedUserActor or 9 more`

      - `APIActor object`

        - `type: optional "api_actor"`

          default: api_actor

        - `api_key_id: string`

        - `ip_address: string`

        - `user_agent: string`

      - `UserActor object`

        - `type: optional "user_actor"`

          default: user_actor

        - `email_address: string`

          format: email

        - `ip_address: string`

        - `user_agent: string`

        - `user_id: string`

      - `UnauthenticatedUserActor object`

        - `type: optional "unauthenticated_user_actor"`

          default: unauthenticated_user_actor

        - `ip_address: string`

        - `user_agent: string`

        - `unauthenticated_email_address: optional string or null`

          format: email

      - `AnthropicActor object`

        - `type: optional "anthropic_actor"`

          default: anthropic_actor

        - `email_address: optional string or null`

          format: email

      - `SystemActor object`

        Automated background processing performed by Anthropic systems, acting
        without a user or customer credential.

        - `type: optional "system_actor"`

          default: system_actor

        - `service: optional string or null`

          Name of the automated process that performed the action, when known.

      - `AgentActor object`

        An agent acting under its own identity rather than a user's.

        - `type: optional "agent_actor"`

          default: agent_actor

        - `agent_id: string`

          The agent's ID, such as "cagt_01HX...".

      - `AdminAPIKeyActor object`

        - `type: optional "admin_api_key_actor"`

          default: admin_api_key_actor

        - `admin_api_key_id: string`

        - `ip_address: string`

        - `user_agent: string`

      - `ServiceAccountActor object`

        - `type: optional "service_account_actor"`

          default: service_account_actor

        - `ip_address: string`

        - `service_account_id: string`

        - `user_agent: string`

      - `ScimDirectorySyncActor object`

        - `type: optional "scim_directory_sync_actor"`

          default: scim_directory_sync_actor

        - `directory_id: string`

        - `workos_event_id: string`

        - `idp_connection_type: optional string or null`

      - `FederatedIdentityActor object`

        A federated external workload authenticated via a verified OIDC token.

        Carries the verified issuer, subject, and audience claims from the
        presented JWT.

        - `type: optional "federated_identity_actor"`

          default: federated_identity_actor

        - `issuer: string`

        - `subject: string`

        - `audience: optional array of string`

        - `ip_address: optional string or null`

        - `user_agent: optional string or null`

      - `FederatedActor object`

        An external identity asserted by a trusted provider — a cloud-provider
        gateway or a customer-registered federation issuer — acting without an
        Anthropic-provisioned account or service account.

        - `type: optional "federated_actor"`

          default: federated_actor

        - `provider: Aws or Azure or Gcp or Oidc`

          - `Aws object`

            Asserting party: the AWS account the organization is bound to.

            - `type: optional "aws"`

              default: aws

            - `account_id: string`

            - `signed_principal: string`

              The AWS-signed ARN of the IAM principal that requested the token.

          - `Azure object`

            Asserting party: the Azure subscription the organization is bound to.

            - `type: optional "azure"`

              default: azure

            - `subscription_id: string`

          - `Gcp object`

            Asserting party: the GCP project the organization is bound to.

            - `type: optional "gcp"`

              default: gcp

            - `project_number: string`

          - `Oidc object`

            Asserting party: a customer-registered OIDC federation issuer.

            - `type: optional "oidc"`

              default: oidc

            - `issuer: optional string or null`

              The federation issuer's URL. Null when the presented credential failed verification.

        - `ip_address: optional string or null`

        - `subject: optional string or null`

          The provider's verified identifier for the caller; its form depends on the provider.

        - `user_agent: optional string or null`

      - `AttestedDeviceActor object`

        An attested mobile device authenticated via Apple App Attest.

        - `type: optional "attested_device_actor"`

          default: attested_device_actor

        - `external_client_id: string`

        - `kid_hash: string`

        - `ip_address: optional string or null`

        - `user_agent: optional string or null`

    - `id: optional string`

      Unique identifier for the activity e.g. 'activity_abcd1234'

    - `created_at: optional string`

      When this activity occurred.

      format: date-time

    - `organization_id: optional string or null`

      Organization ID this activity is associated with

    - `organization_uuid: optional string or null`

      Organization UUID where the activity occurred. Null when the activity is not tied to an organization (for example, login and logout events or calls to the Compliance API).

  - `PlatformAgentArchived object`

    An agent was archived on the API platform.

    - `type: optional "platform_agent_archived"`

      default: platform_agent_archived

    - `actor: APIActor or UserActor or UnauthenticatedUserActor or 9 more`

      - `APIActor object`

        - `type: optional "api_actor"`

          default: api_actor

        - `api_key_id: string`

        - `ip_address: string`

        - `user_agent: string`

      - `UserActor object`

        - `type: optional "user_actor"`

          default: user_actor

        - `email_address: string`

          format: email

        - `ip_address: string`

        - `user_agent: string`

        - `user_id: string`

      - `UnauthenticatedUserActor object`

        - `type: optional "unauthenticated_user_actor"`

          default: unauthenticated_user_actor

        - `ip_address: string`

        - `user_agent: string`

        - `unauthenticated_email_address: optional string or null`

          format: email

      - `AnthropicActor object`

        - `type: optional "anthropic_actor"`

          default: anthropic_actor

        - `email_address: optional string or null`

          format: email

      - `SystemActor object`

        Automated background processing performed by Anthropic systems, acting
        without a user or customer credential.

        - `type: optional "system_actor"`

          default: system_actor

        - `service: optional string or null`

          Name of the automated process that performed the action, when known.

      - `AgentActor object`

        An agent acting under its own identity rather than a user's.

        - `type: optional "agent_actor"`

          default: agent_actor

        - `agent_id: string`

          The agent's ID, such as "cagt_01HX...".

      - `AdminAPIKeyActor object`

        - `type: optional "admin_api_key_actor"`

          default: admin_api_key_actor

        - `admin_api_key_id: string`

        - `ip_address: string`

        - `user_agent: string`

      - `ServiceAccountActor object`

        - `type: optional "service_account_actor"`

          default: service_account_actor

        - `ip_address: string`

        - `service_account_id: string`

        - `user_agent: string`

      - `ScimDirectorySyncActor object`

        - `type: optional "scim_directory_sync_actor"`

          default: scim_directory_sync_actor

        - `directory_id: string`

        - `workos_event_id: string`

        - `idp_connection_type: optional string or null`

      - `FederatedIdentityActor object`

        A federated external workload authenticated via a verified OIDC token.

        Carries the verified issuer, subject, and audience claims from the
        presented JWT.

        - `type: optional "federated_identity_actor"`

          default: federated_identity_actor

        - `issuer: string`

        - `subject: string`

        - `audience: optional array of string`

        - `ip_address: optional string or null`

        - `user_agent: optional string or null`

      - `FederatedActor object`

        An external identity asserted by a trusted provider — a cloud-provider
        gateway or a customer-registered federation issuer — acting without an
        Anthropic-provisioned account or service account.

        - `type: optional "federated_actor"`

          default: federated_actor

        - `provider: Aws or Azure or Gcp or Oidc`

          - `Aws object`

            Asserting party: the AWS account the organization is bound to.

            - `type: optional "aws"`

              default: aws

            - `account_id: string`

            - `signed_principal: string`

              The AWS-signed ARN of the IAM principal that requested the token.

          - `Azure object`

            Asserting party: the Azure subscription the organization is bound to.

            - `type: optional "azure"`

              default: azure

            - `subscription_id: string`

          - `Gcp object`

            Asserting party: the GCP project the organization is bound to.

            - `type: optional "gcp"`

              default: gcp

            - `project_number: string`

          - `Oidc object`

            Asserting party: a customer-registered OIDC federation issuer.

            - `type: optional "oidc"`

              default: oidc

            - `issuer: optional string or null`

              The federation issuer's URL. Null when the presented credential failed verification.

        - `ip_address: optional string or null`

        - `subject: optional string or null`

          The provider's verified identifier for the caller; its form depends on the provider.

        - `user_agent: optional string or null`

      - `AttestedDeviceActor object`

        An attested mobile device authenticated via Apple App Attest.

        - `type: optional "attested_device_actor"`

          default: attested_device_actor

        - `external_client_id: string`

        - `kid_hash: string`

        - `ip_address: optional string or null`

        - `user_agent: optional string or null`

    - `agent_id: string`

      The agent that was archived, e.g. "agent_01HX...".

    - `id: optional string`

      Unique identifier for the activity e.g. 'activity_abcd1234'

    - `created_at: optional string`

      When this activity occurred.

      format: date-time

    - `organization_id: optional string or null`

      Organization ID this activity is associated with

    - `organization_uuid: optional string or null`

      Organization UUID where the activity occurred. Null when the activity is not tied to an organization (for example, login and logout events or calls to the Compliance API).

    - `workspace_id: optional string or null`

      Tagged workspace ID, e.g. "wrkspc_01HX...". Optional because org-scoped credentials may not resolve a workspace at request time.

  - `PlatformAgentCreated object`

    An agent was created on the API platform.

    - `type: optional "platform_agent_created"`

      default: platform_agent_created

    - `actor: APIActor or UserActor or UnauthenticatedUserActor or 9 more`

      - `APIActor object`

        - `type: optional "api_actor"`

          default: api_actor

        - `api_key_id: string`

        - `ip_address: string`

        - `user_agent: string`

      - `UserActor object`

        - `type: optional "user_actor"`

          default: user_actor

        - `email_address: string`

          format: email

        - `ip_address: string`

        - `user_agent: string`

        - `user_id: string`

      - `UnauthenticatedUserActor object`

        - `type: optional "unauthenticated_user_actor"`

          default: unauthenticated_user_actor

        - `ip_address: string`

        - `user_agent: string`

        - `unauthenticated_email_address: optional string or null`

          format: email

      - `AnthropicActor object`

        - `type: optional "anthropic_actor"`

          default: anthropic_actor

        - `email_address: optional string or null`

          format: email

      - `SystemActor object`

        Automated background processing performed by Anthropic systems, acting
        without a user or customer credential.

        - `type: optional "system_actor"`

          default: system_actor

        - `service: optional string or null`

          Name of the automated process that performed the action, when known.

      - `AgentActor object`

        An agent acting under its own identity rather than a user's.

        - `type: optional "agent_actor"`

          default: agent_actor

        - `agent_id: string`

          The agent's ID, such as "cagt_01HX...".

      - `AdminAPIKeyActor object`

        - `type: optional "admin_api_key_actor"`

          default: admin_api_key_actor

        - `admin_api_key_id: string`

        - `ip_address: string`

        - `user_agent: string`

      - `ServiceAccountActor object`

        - `type: optional "service_account_actor"`

          default: service_account_actor

        - `ip_address: string`

        - `service_account_id: string`

        - `user_agent: string`

      - `ScimDirectorySyncActor object`

        - `type: optional "scim_directory_sync_actor"`

          default: scim_directory_sync_actor

        - `directory_id: string`

        - `workos_event_id: string`

        - `idp_connection_type: optional string or null`

      - `FederatedIdentityActor object`

        A federated external workload authenticated via a verified OIDC token.

        Carries the verified issuer, subject, and audience claims from the
        presented JWT.

        - `type: optional "federated_identity_actor"`

          default: federated_identity_actor

        - `issuer: string`

        - `subject: string`

        - `audience: optional array of string`

        - `ip_address: optional string or null`

        - `user_agent: optional string or null`

      - `FederatedActor object`

        An external identity asserted by a trusted provider — a cloud-provider
        gateway or a customer-registered federation issuer — acting without an
        Anthropic-provisioned account or service account.

        - `type: optional "federated_actor"`

          default: federated_actor

        - `provider: Aws or Azure or Gcp or Oidc`

          - `Aws object`

            Asserting party: the AWS account the organization is bound to.

            - `type: optional "aws"`

              default: aws

            - `account_id: string`

            - `signed_principal: string`

              The AWS-signed ARN of the IAM principal that requested the token.

          - `Azure object`

            Asserting party: the Azure subscription the organization is bound to.

            - `type: optional "azure"`

              default: azure

            - `subscription_id: string`

          - `Gcp object`

            Asserting party: the GCP project the organization is bound to.

            - `type: optional "gcp"`

              default: gcp

            - `project_number: string`

          - `Oidc object`

            Asserting party: a customer-registered OIDC federation issuer.

            - `type: optional "oidc"`

              default: oidc

            - `issuer: optional string or null`

              The federation issuer's URL. Null when the presented credential failed verification.

        - `ip_address: optional string or null`

        - `subject: optional string or null`

          The provider's verified identifier for the caller; its form depends on the provider.

        - `user_agent: optional string or null`

      - `AttestedDeviceActor object`

        An attested mobile device authenticated via Apple App Attest.

        - `type: optional "attested_device_actor"`

          default: attested_device_actor

        - `external_client_id: string`

        - `kid_hash: string`

        - `ip_address: optional string or null`

        - `user_agent: optional string or null`

    - `agent_id: string`

      The agent that was created, e.g. "agent_01HX...".

    - `id: optional string`

      Unique identifier for the activity e.g. 'activity_abcd1234'

    - `created_at: optional string`

      When this activity occurred.

      format: date-time

    - `organization_id: optional string or null`

      Organization ID this activity is associated with

    - `organization_uuid: optional string or null`

      Organization UUID where the activity occurred. Null when the activity is not tied to an organization (for example, login and logout events or calls to the Compliance API).

    - `workspace_id: optional string or null`

      Tagged workspace ID, e.g. "wrkspc_01HX...". Optional because org-scoped credentials may not resolve a workspace at request time.

  - `PlatformAgentDeleted object`

    An agent was deleted from the API platform.

    - `type: optional "platform_agent_deleted"`

      default: platform_agent_deleted

    - `actor: APIActor or UserActor or UnauthenticatedUserActor or 9 more`

      - `APIActor object`

        - `type: optional "api_actor"`

          default: api_actor

        - `api_key_id: string`

        - `ip_address: string`

        - `user_agent: string`

      - `UserActor object`

        - `type: optional "user_actor"`

          default: user_actor

        - `email_address: string`

          format: email

        - `ip_address: string`

        - `user_agent: string`

        - `user_id: string`

      - `UnauthenticatedUserActor object`

        - `type: optional "unauthenticated_user_actor"`

          default: unauthenticated_user_actor

        - `ip_address: string`

        - `user_agent: string`

        - `unauthenticated_email_address: optional string or null`

          format: email

      - `AnthropicActor object`

        - `type: optional "anthropic_actor"`

          default: anthropic_actor

        - `email_address: optional string or null`

          format: email

      - `SystemActor object`

        Automated background processing performed by Anthropic systems, acting
        without a user or customer credential.

        - `type: optional "system_actor"`

          default: system_actor

        - `service: optional string or null`

          Name of the automated process that performed the action, when known.

      - `AgentActor object`

        An agent acting under its own identity rather than a user's.

        - `type: optional "agent_actor"`

          default: agent_actor

        - `agent_id: string`

          The agent's ID, such as "cagt_01HX...".

      - `AdminAPIKeyActor object`

        - `type: optional "admin_api_key_actor"`

          default: admin_api_key_actor

        - `admin_api_key_id: string`

        - `ip_address: string`

        - `user_agent: string`

      - `ServiceAccountActor object`

        - `type: optional "service_account_actor"`

          default: service_account_actor

        - `ip_address: string`

        - `service_account_id: string`

        - `user_agent: string`

      - `ScimDirectorySyncActor object`

        - `type: optional "scim_directory_sync_actor"`

          default: scim_directory_sync_actor

        - `directory_id: string`

        - `workos_event_id: string`

        - `idp_connection_type: optional string or null`

      - `FederatedIdentityActor object`

        A federated external workload authenticated via a verified OIDC token.

        Carries the verified issuer, subject, and audience claims from the
        presented JWT.

        - `type: optional "federated_identity_actor"`

          default: federated_identity_actor

        - `issuer: string`

        - `subject: string`

        - `audience: optional array of string`

        - `ip_address: optional string or null`

        - `user_agent: optional string or null`

      - `FederatedActor object`

        An external identity asserted by a trusted provider — a cloud-provider
        gateway or a customer-registered federation issuer — acting without an
        Anthropic-provisioned account or service account.

        - `type: optional "federated_actor"`

          default: federated_actor

        - `provider: Aws or Azure or Gcp or Oidc`

          - `Aws object`

            Asserting party: the AWS account the organization is bound to.

            - `type: optional "aws"`

              default: aws

            - `account_id: string`

            - `signed_principal: string`

              The AWS-signed ARN of the IAM principal that requested the token.

          - `Azure object`

            Asserting party: the Azure subscription the organization is bound to.

            - `type: optional "azure"`

              default: azure

            - `subscription_id: string`

          - `Gcp object`

            Asserting party: the GCP project the organization is bound to.

            - `type: optional "gcp"`

              default: gcp

            - `project_number: string`

          - `Oidc object`

            Asserting party: a customer-registered OIDC federation issuer.

            - `type: optional "oidc"`

              default: oidc

            - `issuer: optional string or null`

              The federation issuer's URL. Null when the presented credential failed verification.

        - `ip_address: optional string or null`

        - `subject: optional string or null`

          The provider's verified identifier for the caller; its form depends on the provider.

        - `user_agent: optional string or null`

      - `AttestedDeviceActor object`

        An attested mobile device authenticated via Apple App Attest.

        - `type: optional "attested_device_actor"`

          default: attested_device_actor

        - `external_client_id: string`

        - `kid_hash: string`

        - `ip_address: optional string or null`

        - `user_agent: optional string or null`

    - `agent_id: string`

      The agent that was deleted, e.g. "agent_01HX...".

    - `id: optional string`

      Unique identifier for the activity e.g. 'activity_abcd1234'

    - `created_at: optional string`

      When this activity occurred.

      format: date-time

    - `organization_id: optional string or null`

      Organization ID this activity is associated with

    - `organization_uuid: optional string or null`

      Organization UUID where the activity occurred. Null when the activity is not tied to an organization (for example, login and logout events or calls to the Compliance API).

    - `workspace_id: optional string or null`

      Tagged workspace ID, e.g. "wrkspc_01HX...". Optional because org-scoped credentials may not resolve a workspace at request time.

  - `PlatformAgentDeploymentArchived object`

    An agent deployment was archived on the API platform.

    - `type: optional "platform_agent_deployment_archived"`

      default: platform_agent_deployment_archived

    - `actor: APIActor or UserActor or UnauthenticatedUserActor or 9 more`

      - `APIActor object`

        - `type: optional "api_actor"`

          default: api_actor

        - `api_key_id: string`

        - `ip_address: string`

        - `user_agent: string`

      - `UserActor object`

        - `type: optional "user_actor"`

          default: user_actor

        - `email_address: string`

          format: email

        - `ip_address: string`

        - `user_agent: string`

        - `user_id: string`

      - `UnauthenticatedUserActor object`

        - `type: optional "unauthenticated_user_actor"`

          default: unauthenticated_user_actor

        - `ip_address: string`

        - `user_agent: string`

        - `unauthenticated_email_address: optional string or null`

          format: email

      - `AnthropicActor object`

        - `type: optional "anthropic_actor"`

          default: anthropic_actor

        - `email_address: optional string or null`

          format: email

      - `SystemActor object`

        Automated background processing performed by Anthropic systems, acting
        without a user or customer credential.

        - `type: optional "system_actor"`

          default: system_actor

        - `service: optional string or null`

          Name of the automated process that performed the action, when known.

      - `AgentActor object`

        An agent acting under its own identity rather than a user's.

        - `type: optional "agent_actor"`

          default: agent_actor

        - `agent_id: string`

          The agent's ID, such as "cagt_01HX...".

      - `AdminAPIKeyActor object`

        - `type: optional "admin_api_key_actor"`

          default: admin_api_key_actor

        - `admin_api_key_id: string`

        - `ip_address: string`

        - `user_agent: string`

      - `ServiceAccountActor object`

        - `type: optional "service_account_actor"`

          default: service_account_actor

        - `ip_address: string`

        - `service_account_id: string`

        - `user_agent: string`

      - `ScimDirectorySyncActor object`

        - `type: optional "scim_directory_sync_actor"`

          default: scim_directory_sync_actor

        - `directory_id: string`

        - `workos_event_id: string`

        - `idp_connection_type: optional string or null`

      - `FederatedIdentityActor object`

        A federated external workload authenticated via a verified OIDC token.

        Carries the verified issuer, subject, and audience claims from the
        presented JWT.

        - `type: optional "federated_identity_actor"`

          default: federated_identity_actor

        - `issuer: string`

        - `subject: string`

        - `audience: optional array of string`

        - `ip_address: optional string or null`

        - `user_agent: optional string or null`

      - `FederatedActor object`

        An external identity asserted by a trusted provider — a cloud-provider
        gateway or a customer-registered federation issuer — acting without an
        Anthropic-provisioned account or service account.

        - `type: optional "federated_actor"`

          default: federated_actor

        - `provider: Aws or Azure or Gcp or Oidc`

          - `Aws object`

            Asserting party: the AWS account the organization is bound to.

            - `type: optional "aws"`

              default: aws

            - `account_id: string`

            - `signed_principal: string`

              The AWS-signed ARN of the IAM principal that requested the token.

          - `Azure object`

            Asserting party: the Azure subscription the organization is bound to.

            - `type: optional "azure"`

              default: azure

            - `subscription_id: string`

          - `Gcp object`

            Asserting party: the GCP project the organization is bound to.

            - `type: optional "gcp"`

              default: gcp

            - `project_number: string`

          - `Oidc object`

            Asserting party: a customer-registered OIDC federation issuer.

            - `type: optional "oidc"`

              default: oidc

            - `issuer: optional string or null`

              The federation issuer's URL. Null when the presented credential failed verification.

        - `ip_address: optional string or null`

        - `subject: optional string or null`

          The provider's verified identifier for the caller; its form depends on the provider.

        - `user_agent: optional string or null`

      - `AttestedDeviceActor object`

        An attested mobile device authenticated via Apple App Attest.

        - `type: optional "attested_device_actor"`

          default: attested_device_actor

        - `external_client_id: string`

        - `kid_hash: string`

        - `ip_address: optional string or null`

        - `user_agent: optional string or null`

    - `deployment_id: string`

      The agent deployment that was archived, e.g. "depl_01HX...".

    - `id: optional string`

      Unique identifier for the activity e.g. 'activity_abcd1234'

    - `created_at: optional string`

      When this activity occurred.

      format: date-time

    - `organization_id: optional string or null`

      Organization ID this activity is associated with

    - `organization_uuid: optional string or null`

      Organization UUID where the activity occurred. Null when the activity is not tied to an organization (for example, login and logout events or calls to the Compliance API).

    - `workspace_id: optional string or null`

      Tagged workspace ID, e.g. "wrkspc_01HX...". Optional because org-scoped credentials may not resolve a workspace at request time.

  - `PlatformAgentDeploymentCreated object`

    An agent deployment was created on the API platform.

    - `type: optional "platform_agent_deployment_created"`

      default: platform_agent_deployment_created

    - `actor: APIActor or UserActor or UnauthenticatedUserActor or 9 more`

      - `APIActor object`

        - `type: optional "api_actor"`

          default: api_actor

        - `api_key_id: string`

        - `ip_address: string`

        - `user_agent: string`

      - `UserActor object`

        - `type: optional "user_actor"`

          default: user_actor

        - `email_address: string`

          format: email

        - `ip_address: string`

        - `user_agent: string`

        - `user_id: string`

      - `UnauthenticatedUserActor object`

        - `type: optional "unauthenticated_user_actor"`

          default: unauthenticated_user_actor

        - `ip_address: string`

        - `user_agent: string`

        - `unauthenticated_email_address: optional string or null`

          format: email

      - `AnthropicActor object`

        - `type: optional "anthropic_actor"`

          default: anthropic_actor

        - `email_address: optional string or null`

          format: email

      - `SystemActor object`

        Automated background processing performed by Anthropic systems, acting
        without a user or customer credential.

        - `type: optional "system_actor"`

          default: system_actor

        - `service: optional string or null`

          Name of the automated process that performed the action, when known.

      - `AgentActor object`

        An agent acting under its own identity rather than a user's.

        - `type: optional "agent_actor"`

          default: agent_actor

        - `agent_id: string`

          The agent's ID, such as "cagt_01HX...".

      - `AdminAPIKeyActor object`

        - `type: optional "admin_api_key_actor"`

          default: admin_api_key_actor

        - `admin_api_key_id: string`

        - `ip_address: string`

        - `user_agent: string`

      - `ServiceAccountActor object`

        - `type: optional "service_account_actor"`

          default: service_account_actor

        - `ip_address: string`

        - `service_account_id: string`

        - `user_agent: string`

      - `ScimDirectorySyncActor object`

        - `type: optional "scim_directory_sync_actor"`

          default: scim_directory_sync_actor

        - `directory_id: string`

        - `workos_event_id: string`

        - `idp_connection_type: optional string or null`

      - `FederatedIdentityActor object`

        A federated external workload authenticated via a verified OIDC token.

        Carries the verified issuer, subject, and audience claims from the
        presented JWT.

        - `type: optional "federated_identity_actor"`

          default: federated_identity_actor

        - `issuer: string`

        - `subject: string`

        - `audience: optional array of string`

        - `ip_address: optional string or null`

        - `user_agent: optional string or null`

      - `FederatedActor object`

        An external identity asserted by a trusted provider — a cloud-provider
        gateway or a customer-registered federation issuer — acting without an
        Anthropic-provisioned account or service account.

        - `type: optional "federated_actor"`

          default: federated_actor

        - `provider: Aws or Azure or Gcp or Oidc`

          - `Aws object`

            Asserting party: the AWS account the organization is bound to.

            - `type: optional "aws"`

              default: aws

            - `account_id: string`

            - `signed_principal: string`

              The AWS-signed ARN of the IAM principal that requested the token.

          - `Azure object`

            Asserting party: the Azure subscription the organization is bound to.

            - `type: optional "azure"`

              default: azure

            - `subscription_id: string`

          - `Gcp object`

            Asserting party: the GCP project the organization is bound to.

            - `type: optional "gcp"`

              default: gcp

            - `project_number: string`

          - `Oidc object`

            Asserting party: a customer-registered OIDC federation issuer.

            - `type: optional "oidc"`

              default: oidc

            - `issuer: optional string or null`

              The federation issuer's URL. Null when the presented credential failed verification.

        - `ip_address: optional string or null`

        - `subject: optional string or null`

          The provider's verified identifier for the caller; its form depends on the provider.

        - `user_agent: optional string or null`

      - `AttestedDeviceActor object`

        An attested mobile device authenticated via Apple App Attest.

        - `type: optional "attested_device_actor"`

          default: attested_device_actor

        - `external_client_id: string`

        - `kid_hash: string`

        - `ip_address: optional string or null`

        - `user_agent: optional string or null`

    - `deployment_id: string`

      The agent deployment that was created, e.g. "depl_01HX...".

    - `id: optional string`

      Unique identifier for the activity e.g. 'activity_abcd1234'

    - `created_at: optional string`

      When this activity occurred.

      format: date-time

    - `organization_id: optional string or null`

      Organization ID this activity is associated with

    - `organization_uuid: optional string or null`

      Organization UUID where the activity occurred. Null when the activity is not tied to an organization (for example, login and logout events or calls to the Compliance API).

    - `workspace_id: optional string or null`

      Tagged workspace ID, e.g. "wrkspc_01HX...". Optional because org-scoped credentials may not resolve a workspace at request time.

  - `PlatformAgentDeploymentDeleted object`

    An agent deployment was deleted from the API platform.

    - `type: optional "platform_agent_deployment_deleted"`

      default: platform_agent_deployment_deleted

    - `actor: APIActor or UserActor or UnauthenticatedUserActor or 9 more`

      - `APIActor object`

        - `type: optional "api_actor"`

          default: api_actor

        - `api_key_id: string`

        - `ip_address: string`

        - `user_agent: string`

      - `UserActor object`

        - `type: optional "user_actor"`

          default: user_actor

        - `email_address: string`

          format: email

        - `ip_address: string`

        - `user_agent: string`

        - `user_id: string`

      - `UnauthenticatedUserActor object`

        - `type: optional "unauthenticated_user_actor"`

          default: unauthenticated_user_actor

        - `ip_address: string`

        - `user_agent: string`

        - `unauthenticated_email_address: optional string or null`

          format: email

      - `AnthropicActor object`

        - `type: optional "anthropic_actor"`

          default: anthropic_actor

        - `email_address: optional string or null`

          format: email

      - `SystemActor object`

        Automated background processing performed by Anthropic systems, acting
        without a user or customer credential.

        - `type: optional "system_actor"`

          default: system_actor

        - `service: optional string or null`

          Name of the automated process that performed the action, when known.

      - `AgentActor object`

        An agent acting under its own identity rather than a user's.

        - `type: optional "agent_actor"`

          default: agent_actor

        - `agent_id: string`

          The agent's ID, such as "cagt_01HX...".

      - `AdminAPIKeyActor object`

        - `type: optional "admin_api_key_actor"`

          default: admin_api_key_actor

        - `admin_api_key_id: string`

        - `ip_address: string`

        - `user_agent: string`

      - `ServiceAccountActor object`

        - `type: optional "service_account_actor"`

          default: service_account_actor

        - `ip_address: string`

        - `service_account_id: string`

        - `user_agent: string`

      - `ScimDirectorySyncActor object`

        - `type: optional "scim_directory_sync_actor"`

          default: scim_directory_sync_actor

        - `directory_id: string`

        - `workos_event_id: string`

        - `idp_connection_type: optional string or null`

      - `FederatedIdentityActor object`

        A federated external workload authenticated via a verified OIDC token.

        Carries the verified issuer, subject, and audience claims from the
        presented JWT.

        - `type: optional "federated_identity_actor"`

          default: federated_identity_actor

        - `issuer: string`

        - `subject: string`

        - `audience: optional array of string`

        - `ip_address: optional string or null`

        - `user_agent: optional string or null`

      - `FederatedActor object`

        An external identity asserted by a trusted provider — a cloud-provider
        gateway or a customer-registered federation issuer — acting without an
        Anthropic-provisioned account or service account.

        - `type: optional "federated_actor"`

          default: federated_actor

        - `provider: Aws or Azure or Gcp or Oidc`

          - `Aws object`

            Asserting party: the AWS account the organization is bound to.

            - `type: optional "aws"`

              default: aws

            - `account_id: string`

            - `signed_principal: string`

              The AWS-signed ARN of the IAM principal that requested the token.

          - `Azure object`

            Asserting party: the Azure subscription the organization is bound to.

            - `type: optional "azure"`

              default: azure

            - `subscription_id: string`

          - `Gcp object`

            Asserting party: the GCP project the organization is bound to.

            - `type: optional "gcp"`

              default: gcp

            - `project_number: string`

          - `Oidc object`

            Asserting party: a customer-registered OIDC federation issuer.

            - `type: optional "oidc"`

              default: oidc

            - `issuer: optional string or null`

              The federation issuer's URL. Null when the presented credential failed verification.

        - `ip_address: optional string or null`

        - `subject: optional string or null`

          The provider's verified identifier for the caller; its form depends on the provider.

        - `user_agent: optional string or null`

      - `AttestedDeviceActor object`

        An attested mobile device authenticated via Apple App Attest.

        - `type: optional "attested_device_actor"`

          default: attested_device_actor

        - `external_client_id: string`

        - `kid_hash: string`

        - `ip_address: optional string or null`

        - `user_agent: optional string or null`

    - `deployment_id: string`

      The agent deployment that was deleted, e.g. "depl_01HX...".

    - `id: optional string`

      Unique identifier for the activity e.g. 'activity_abcd1234'

    - `created_at: optional string`

      When this activity occurred.

      format: date-time

    - `organization_id: optional string or null`

      Organization ID this activity is associated with

    - `organization_uuid: optional string or null`

      Organization UUID where the activity occurred. Null when the activity is not tied to an organization (for example, login and logout events or calls to the Compliance API).

    - `workspace_id: optional string or null`

      Tagged workspace ID, e.g. "wrkspc_01HX...". Optional because org-scoped credentials may not resolve a workspace at request time.

  - `PlatformAgentDeploymentPaused object`

    An agent deployment was paused on the API platform.

    - `type: optional "platform_agent_deployment_paused"`

      default: platform_agent_deployment_paused

    - `actor: APIActor or UserActor or UnauthenticatedUserActor or 9 more`

      - `APIActor object`

        - `type: optional "api_actor"`

          default: api_actor

        - `api_key_id: string`

        - `ip_address: string`

        - `user_agent: string`

      - `UserActor object`

        - `type: optional "user_actor"`

          default: user_actor

        - `email_address: string`

          format: email

        - `ip_address: string`

        - `user_agent: string`

        - `user_id: string`

      - `UnauthenticatedUserActor object`

        - `type: optional "unauthenticated_user_actor"`

          default: unauthenticated_user_actor

        - `ip_address: string`

        - `user_agent: string`

        - `unauthenticated_email_address: optional string or null`

          format: email

      - `AnthropicActor object`

        - `type: optional "anthropic_actor"`

          default: anthropic_actor

        - `email_address: optional string or null`

          format: email

      - `SystemActor object`

        Automated background processing performed by Anthropic systems, acting
        without a user or customer credential.

        - `type: optional "system_actor"`

          default: system_actor

        - `service: optional string or null`

          Name of the automated process that performed the action, when known.

      - `AgentActor object`

        An agent acting under its own identity rather than a user's.

        - `type: optional "agent_actor"`

          default: agent_actor

        - `agent_id: string`

          The agent's ID, such as "cagt_01HX...".

      - `AdminAPIKeyActor object`

        - `type: optional "admin_api_key_actor"`

          default: admin_api_key_actor

        - `admin_api_key_id: string`

        - `ip_address: string`

        - `user_agent: string`

      - `ServiceAccountActor object`

        - `type: optional "service_account_actor"`

          default: service_account_actor

        - `ip_address: string`

        - `service_account_id: string`

        - `user_agent: string`

      - `ScimDirectorySyncActor object`

        - `type: optional "scim_directory_sync_actor"`

          default: scim_directory_sync_actor

        - `directory_id: string`

        - `workos_event_id: string`

        - `idp_connection_type: optional string or null`

      - `FederatedIdentityActor object`

        A federated external workload authenticated via a verified OIDC token.

        Carries the verified issuer, subject, and audience claims from the
        presented JWT.

        - `type: optional "federated_identity_actor"`

          default: federated_identity_actor

        - `issuer: string`

        - `subject: string`

        - `audience: optional array of string`

        - `ip_address: optional string or null`

        - `user_agent: optional string or null`

      - `FederatedActor object`

        An external identity asserted by a trusted provider — a cloud-provider
        gateway or a customer-registered federation issuer — acting without an
        Anthropic-provisioned account or service account.

        - `type: optional "federated_actor"`

          default: federated_actor

        - `provider: Aws or Azure or Gcp or Oidc`

          - `Aws object`

            Asserting party: the AWS account the organization is bound to.

            - `type: optional "aws"`

              default: aws

            - `account_id: string`

            - `signed_principal: string`

              The AWS-signed ARN of the IAM principal that requested the token.

          - `Azure object`

            Asserting party: the Azure subscription the organization is bound to.

            - `type: optional "azure"`

              default: azure

            - `subscription_id: string`

          - `Gcp object`

            Asserting party: the GCP project the organization is bound to.

            - `type: optional "gcp"`

              default: gcp

            - `project_number: string`

          - `Oidc object`

            Asserting party: a customer-registered OIDC federation issuer.

            - `type: optional "oidc"`

              default: oidc

            - `issuer: optional string or null`

              The federation issuer's URL. Null when the presented credential failed verification.

        - `ip_address: optional string or null`

        - `subject: optional string or null`

          The provider's verified identifier for the caller; its form depends on the provider.

        - `user_agent: optional string or null`

      - `AttestedDeviceActor object`

        An attested mobile device authenticated via Apple App Attest.

        - `type: optional "attested_device_actor"`

          default: attested_device_actor

        - `external_client_id: string`

        - `kid_hash: string`

        - `ip_address: optional string or null`

        - `user_agent: optional string or null`

    - `deployment_id: string`

      The agent deployment that was paused, e.g. "depl_01HX...".

    - `id: optional string`

      Unique identifier for the activity e.g. 'activity_abcd1234'

    - `created_at: optional string`

      When this activity occurred.

      format: date-time

    - `organization_id: optional string or null`

      Organization ID this activity is associated with

    - `organization_uuid: optional string or null`

      Organization UUID where the activity occurred. Null when the activity is not tied to an organization (for example, login and logout events or calls to the Compliance API).

    - `workspace_id: optional string or null`

      Tagged workspace ID, e.g. "wrkspc_01HX...". Optional because org-scoped credentials may not resolve a workspace at request time.

  - `PlatformAgentDeploymentRunTriggered object`

    An agent deployment was run on demand on the API platform.

    - `type: optional "platform_agent_deployment_run_triggered"`

      default: platform_agent_deployment_run_triggered

    - `actor: APIActor or UserActor or UnauthenticatedUserActor or 9 more`

      - `APIActor object`

        - `type: optional "api_actor"`

          default: api_actor

        - `api_key_id: string`

        - `ip_address: string`

        - `user_agent: string`

      - `UserActor object`

        - `type: optional "user_actor"`

          default: user_actor

        - `email_address: string`

          format: email

        - `ip_address: string`

        - `user_agent: string`

        - `user_id: string`

      - `UnauthenticatedUserActor object`

        - `type: optional "unauthenticated_user_actor"`

          default: unauthenticated_user_actor

        - `ip_address: string`

        - `user_agent: string`

        - `unauthenticated_email_address: optional string or null`

          format: email

      - `AnthropicActor object`

        - `type: optional "anthropic_actor"`

          default: anthropic_actor

        - `email_address: optional string or null`

          format: email

      - `SystemActor object`

        Automated background processing performed by Anthropic systems, acting
        without a user or customer credential.

        - `type: optional "system_actor"`

          default: system_actor

        - `service: optional string or null`

          Name of the automated process that performed the action, when known.

      - `AgentActor object`

        An agent acting under its own identity rather than a user's.

        - `type: optional "agent_actor"`

          default: agent_actor

        - `agent_id: string`

          The agent's ID, such as "cagt_01HX...".

      - `AdminAPIKeyActor object`

        - `type: optional "admin_api_key_actor"`

          default: admin_api_key_actor

        - `admin_api_key_id: string`

        - `ip_address: string`

        - `user_agent: string`

      - `ServiceAccountActor object`

        - `type: optional "service_account_actor"`

          default: service_account_actor

        - `ip_address: string`

        - `service_account_id: string`

        - `user_agent: string`

      - `ScimDirectorySyncActor object`

        - `type: optional "scim_directory_sync_actor"`

          default: scim_directory_sync_actor

        - `directory_id: string`

        - `workos_event_id: string`

        - `idp_connection_type: optional string or null`

      - `FederatedIdentityActor object`

        A federated external workload authenticated via a verified OIDC token.

        Carries the verified issuer, subject, and audience claims from the
        presented JWT.

        - `type: optional "federated_identity_actor"`

          default: federated_identity_actor

        - `issuer: string`

        - `subject: string`

        - `audience: optional array of string`

        - `ip_address: optional string or null`

        - `user_agent: optional string or null`

      - `FederatedActor object`

        An external identity asserted by a trusted provider — a cloud-provider
        gateway or a customer-registered federation issuer — acting without an
        Anthropic-provisioned account or service account.

        - `type: optional "federated_actor"`

          default: federated_actor

        - `provider: Aws or Azure or Gcp or Oidc`

          - `Aws object`

            Asserting party: the AWS account the organization is bound to.

            - `type: optional "aws"`

              default: aws

            - `account_id: string`

            - `signed_principal: string`

              The AWS-signed ARN of the IAM principal that requested the token.

          - `Azure object`

            Asserting party: the Azure subscription the organization is bound to.

            - `type: optional "azure"`

              default: azure

            - `subscription_id: string`

          - `Gcp object`

            Asserting party: the GCP project the organization is bound to.

            - `type: optional "gcp"`

              default: gcp

            - `project_number: string`

          - `Oidc object`

            Asserting party: a customer-registered OIDC federation issuer.

            - `type: optional "oidc"`

              default: oidc

            - `issuer: optional string or null`

              The federation issuer's URL. Null when the presented credential failed verification.

        - `ip_address: optional string or null`

        - `subject: optional string or null`

          The provider's verified identifier for the caller; its form depends on the provider.

        - `user_agent: optional string or null`

      - `AttestedDeviceActor object`

        An attested mobile device authenticated via Apple App Attest.

        - `type: optional "attested_device_actor"`

          default: attested_device_actor

        - `external_client_id: string`

        - `kid_hash: string`

        - `ip_address: optional string or null`

        - `user_agent: optional string or null`

    - `deployment_id: string`

      The agent deployment that was run, e.g. "depl_01HX...".

    - `id: optional string`

      Unique identifier for the activity e.g. 'activity_abcd1234'

    - `created_at: optional string`

      When this activity occurred.

      format: date-time

    - `organization_id: optional string or null`

      Organization ID this activity is associated with

    - `organization_uuid: optional string or null`

      Organization UUID where the activity occurred. Null when the activity is not tied to an organization (for example, login and logout events or calls to the Compliance API).

    - `workspace_id: optional string or null`

      Tagged workspace ID, e.g. "wrkspc_01HX...". Optional because org-scoped credentials may not resolve a workspace at request time.

  - `PlatformAgentDeploymentUnpaused object`

    An agent deployment was resumed on the API platform.

    - `type: optional "platform_agent_deployment_unpaused"`

      default: platform_agent_deployment_unpaused

    - `actor: APIActor or UserActor or UnauthenticatedUserActor or 9 more`

      - `APIActor object`

        - `type: optional "api_actor"`

          default: api_actor

        - `api_key_id: string`

        - `ip_address: string`

        - `user_agent: string`

      - `UserActor object`

        - `type: optional "user_actor"`

          default: user_actor

        - `email_address: string`

          format: email

        - `ip_address: string`

        - `user_agent: string`

        - `user_id: string`

      - `UnauthenticatedUserActor object`

        - `type: optional "unauthenticated_user_actor"`

          default: unauthenticated_user_actor

        - `ip_address: string`

        - `user_agent: string`

        - `unauthenticated_email_address: optional string or null`

          format: email

      - `AnthropicActor object`

        - `type: optional "anthropic_actor"`

          default: anthropic_actor

        - `email_address: optional string or null`

          format: email

      - `SystemActor object`

        Automated background processing performed by Anthropic systems, acting
        without a user or customer credential.

        - `type: optional "system_actor"`

          default: system_actor

        - `service: optional string or null`

          Name of the automated process that performed the action, when known.

      - `AgentActor object`

        An agent acting under its own identity rather than a user's.

        - `type: optional "agent_actor"`

          default: agent_actor

        - `agent_id: string`

          The agent's ID, such as "cagt_01HX...".

      - `AdminAPIKeyActor object`

        - `type: optional "admin_api_key_actor"`

          default: admin_api_key_actor

        - `admin_api_key_id: string`

        - `ip_address: string`

        - `user_agent: string`

      - `ServiceAccountActor object`

        - `type: optional "service_account_actor"`

          default: service_account_actor

        - `ip_address: string`

        - `service_account_id: string`

        - `user_agent: string`

      - `ScimDirectorySyncActor object`

        - `type: optional "scim_directory_sync_actor"`

          default: scim_directory_sync_actor

        - `directory_id: string`

        - `workos_event_id: string`

        - `idp_connection_type: optional string or null`

      - `FederatedIdentityActor object`

        A federated external workload authenticated via a verified OIDC token.

        Carries the verified issuer, subject, and audience claims from the
        presented JWT.

        - `type: optional "federated_identity_actor"`

          default: federated_identity_actor

        - `issuer: string`

        - `subject: string`

        - `audience: optional array of string`

        - `ip_address: optional string or null`

        - `user_agent: optional string or null`

      - `FederatedActor object`

        An external identity asserted by a trusted provider — a cloud-provider
        gateway or a customer-registered federation issuer — acting without an
        Anthropic-provisioned account or service account.

        - `type: optional "federated_actor"`

          default: federated_actor

        - `provider: Aws or Azure or Gcp or Oidc`

          - `Aws object`

            Asserting party: the AWS account the organization is bound to.

            - `type: optional "aws"`

              default: aws

            - `account_id: string`

            - `signed_principal: string`

              The AWS-signed ARN of the IAM principal that requested the token.

          - `Azure object`

            Asserting party: the Azure subscription the organization is bound to.

            - `type: optional "azure"`

              default: azure

            - `subscription_id: string`

          - `Gcp object`

            Asserting party: the GCP project the organization is bound to.

            - `type: optional "gcp"`

              default: gcp

            - `project_number: string`

          - `Oidc object`

            Asserting party: a customer-registered OIDC federation issuer.

            - `type: optional "oidc"`

              default: oidc

            - `issuer: optional string or null`

              The federation issuer's URL. Null when the presented credential failed verification.

        - `ip_address: optional string or null`

        - `subject: optional string or null`

          The provider's verified identifier for the caller; its form depends on the provider.

        - `user_agent: optional string or null`

      - `AttestedDeviceActor object`

        An attested mobile device authenticated via Apple App Attest.

        - `type: optional "attested_device_actor"`

          default: attested_device_actor

        - `external_client_id: string`

        - `kid_hash: string`

        - `ip_address: optional string or null`

        - `user_agent: optional string or null`

    - `deployment_id: string`

      The agent deployment that was resumed, e.g. "depl_01HX...".

    - `id: optional string`

      Unique identifier for the activity e.g. 'activity_abcd1234'

    - `created_at: optional string`

      When this activity occurred.

      format: date-time

    - `organization_id: optional string or null`

      Organization ID this activity is associated with

    - `organization_uuid: optional string or null`

      Organization UUID where the activity occurred. Null when the activity is not tied to an organization (for example, login and logout events or calls to the Compliance API).

    - `workspace_id: optional string or null`

      Tagged workspace ID, e.g. "wrkspc_01HX...". Optional because org-scoped credentials may not resolve a workspace at request time.

  - `PlatformAgentDeploymentUpdated object`

    An agent deployment was updated on the API platform.

    - `type: optional "platform_agent_deployment_updated"`

      default: platform_agent_deployment_updated

    - `actor: APIActor or UserActor or UnauthenticatedUserActor or 9 more`

      - `APIActor object`

        - `type: optional "api_actor"`

          default: api_actor

        - `api_key_id: string`

        - `ip_address: string`

        - `user_agent: string`

      - `UserActor object`

        - `type: optional "user_actor"`

          default: user_actor

        - `email_address: string`

          format: email

        - `ip_address: string`

        - `user_agent: string`

        - `user_id: string`

      - `UnauthenticatedUserActor object`

        - `type: optional "unauthenticated_user_actor"`

          default: unauthenticated_user_actor

        - `ip_address: string`

        - `user_agent: string`

        - `unauthenticated_email_address: optional string or null`

          format: email

      - `AnthropicActor object`

        - `type: optional "anthropic_actor"`

          default: anthropic_actor

        - `email_address: optional string or null`

          format: email

      - `SystemActor object`

        Automated background processing performed by Anthropic systems, acting
        without a user or customer credential.

        - `type: optional "system_actor"`

          default: system_actor

        - `service: optional string or null`

          Name of the automated process that performed the action, when known.

      - `AgentActor object`

        An agent acting under its own identity rather than a user's.

        - `type: optional "agent_actor"`

          default: agent_actor

        - `agent_id: string`

          The agent's ID, such as "cagt_01HX...".

      - `AdminAPIKeyActor object`

        - `type: optional "admin_api_key_actor"`

          default: admin_api_key_actor

        - `admin_api_key_id: string`

        - `ip_address: string`

        - `user_agent: string`

      - `ServiceAccountActor object`

        - `type: optional "service_account_actor"`

          default: service_account_actor

        - `ip_address: string`

        - `service_account_id: string`

        - `user_agent: string`

      - `ScimDirectorySyncActor object`

        - `type: optional "scim_directory_sync_actor"`

          default: scim_directory_sync_actor

        - `directory_id: string`

        - `workos_event_id: string`

        - `idp_connection_type: optional string or null`

      - `FederatedIdentityActor object`

        A federated external workload authenticated via a verified OIDC token.

        Carries the verified issuer, subject, and audience claims from the
        presented JWT.

        - `type: optional "federated_identity_actor"`

          default: federated_identity_actor

        - `issuer: string`

        - `subject: string`

        - `audience: optional array of string`

        - `ip_address: optional string or null`

        - `user_agent: optional string or null`

      - `FederatedActor object`

        An external identity asserted by a trusted provider — a cloud-provider
        gateway or a customer-registered federation issuer — acting without an
        Anthropic-provisioned account or service account.

        - `type: optional "federated_actor"`

          default: federated_actor

        - `provider: Aws or Azure or Gcp or Oidc`

          - `Aws object`

            Asserting party: the AWS account the organization is bound to.

            - `type: optional "aws"`

              default: aws

            - `account_id: string`

            - `signed_principal: string`

              The AWS-signed ARN of the IAM principal that requested the token.

          - `Azure object`

            Asserting party: the Azure subscription the organization is bound to.

            - `type: optional "azure"`

              default: azure

            - `subscription_id: string`

          - `Gcp object`

            Asserting party: the GCP project the organization is bound to.

            - `type: optional "gcp"`

              default: gcp

            - `project_number: string`

          - `Oidc object`

            Asserting party: a customer-registered OIDC federation issuer.

            - `type: optional "oidc"`

              default: oidc

            - `issuer: optional string or null`

              The federation issuer's URL. Null when the presented credential failed verification.

        - `ip_address: optional string or null`

        - `subject: optional string or null`

          The provider's verified identifier for the caller; its form depends on the provider.

        - `user_agent: optional string or null`

      - `AttestedDeviceActor object`

        An attested mobile device authenticated via Apple App Attest.

        - `type: optional "attested_device_actor"`

          default: attested_device_actor

        - `external_client_id: string`

        - `kid_hash: string`

        - `ip_address: optional string or null`

        - `user_agent: optional string or null`

    - `deployment_id: string`

      The agent deployment that was updated, e.g. "depl_01HX...".

    - `id: optional string`

      Unique identifier for the activity e.g. 'activity_abcd1234'

    - `created_at: optional string`

      When this activity occurred.

      format: date-time

    - `organization_id: optional string or null`

      Organization ID this activity is associated with

    - `organization_uuid: optional string or null`

      Organization UUID where the activity occurred. Null when the activity is not tied to an organization (for example, login and logout events or calls to the Compliance API).

    - `workspace_id: optional string or null`

      Tagged workspace ID, e.g. "wrkspc_01HX...". Optional because org-scoped credentials may not resolve a workspace at request time.

  - `PlatformAgentSessionArchived object`

    An agent session was archived on the API platform.

    - `type: optional "platform_agent_session_archived"`

      default: platform_agent_session_archived

    - `actor: APIActor or UserActor or UnauthenticatedUserActor or 9 more`

      - `APIActor object`

        - `type: optional "api_actor"`

          default: api_actor

        - `api_key_id: string`

        - `ip_address: string`

        - `user_agent: string`

      - `UserActor object`

        - `type: optional "user_actor"`

          default: user_actor

        - `email_address: string`

          format: email

        - `ip_address: string`

        - `user_agent: string`

        - `user_id: string`

      - `UnauthenticatedUserActor object`

        - `type: optional "unauthenticated_user_actor"`

          default: unauthenticated_user_actor

        - `ip_address: string`

        - `user_agent: string`

        - `unauthenticated_email_address: optional string or null`

          format: email

      - `AnthropicActor object`

        - `type: optional "anthropic_actor"`

          default: anthropic_actor

        - `email_address: optional string or null`

          format: email

      - `SystemActor object`

        Automated background processing performed by Anthropic systems, acting
        without a user or customer credential.

        - `type: optional "system_actor"`

          default: system_actor

        - `service: optional string or null`

          Name of the automated process that performed the action, when known.

      - `AgentActor object`

        An agent acting under its own identity rather than a user's.

        - `type: optional "agent_actor"`

          default: agent_actor

        - `agent_id: string`

          The agent's ID, such as "cagt_01HX...".

      - `AdminAPIKeyActor object`

        - `type: optional "admin_api_key_actor"`

          default: admin_api_key_actor

        - `admin_api_key_id: string`

        - `ip_address: string`

        - `user_agent: string`

      - `ServiceAccountActor object`

        - `type: optional "service_account_actor"`

          default: service_account_actor

        - `ip_address: string`

        - `service_account_id: string`

        - `user_agent: string`

      - `ScimDirectorySyncActor object`

        - `type: optional "scim_directory_sync_actor"`

          default: scim_directory_sync_actor

        - `directory_id: string`

        - `workos_event_id: string`

        - `idp_connection_type: optional string or null`

      - `FederatedIdentityActor object`

        A federated external workload authenticated via a verified OIDC token.

        Carries the verified issuer, subject, and audience claims from the
        presented JWT.

        - `type: optional "federated_identity_actor"`

          default: federated_identity_actor

        - `issuer: string`

        - `subject: string`

        - `audience: optional array of string`

        - `ip_address: optional string or null`

        - `user_agent: optional string or null`

      - `FederatedActor object`

        An external identity asserted by a trusted provider — a cloud-provider
        gateway or a customer-registered federation issuer — acting without an
        Anthropic-provisioned account or service account.

        - `type: optional "federated_actor"`

          default: federated_actor

        - `provider: Aws or Azure or Gcp or Oidc`

          - `Aws object`

            Asserting party: the AWS account the organization is bound to.

            - `type: optional "aws"`

              default: aws

            - `account_id: string`

            - `signed_principal: string`

              The AWS-signed ARN of the IAM principal that requested the token.

          - `Azure object`

            Asserting party: the Azure subscription the organization is bound to.

            - `type: optional "azure"`

              default: azure

            - `subscription_id: string`

          - `Gcp object`

            Asserting party: the GCP project the organization is bound to.

            - `type: optional "gcp"`

              default: gcp

            - `project_number: string`

          - `Oidc object`

            Asserting party: a customer-registered OIDC federation issuer.

            - `type: optional "oidc"`

              default: oidc

            - `issuer: optional string or null`

              The federation issuer's URL. Null when the presented credential failed verification.

        - `ip_address: optional string or null`

        - `subject: optional string or null`

          The provider's verified identifier for the caller; its form depends on the provider.

        - `user_agent: optional string or null`

      - `AttestedDeviceActor object`

        An attested mobile device authenticated via Apple App Attest.

        - `type: optional "attested_device_actor"`

          default: attested_device_actor

        - `external_client_id: string`

        - `kid_hash: string`

        - `ip_address: optional string or null`

        - `user_agent: optional string or null`

    - `session_id: string`

      The agent session that was archived, e.g. "session_01HX...".

    - `id: optional string`

      Unique identifier for the activity e.g. 'activity_abcd1234'

    - `created_at: optional string`

      When this activity occurred.

      format: date-time

    - `organization_id: optional string or null`

      Organization ID this activity is associated with

    - `organization_uuid: optional string or null`

      Organization UUID where the activity occurred. Null when the activity is not tied to an organization (for example, login and logout events or calls to the Compliance API).

    - `workspace_id: optional string or null`

      Tagged workspace ID, e.g. "wrkspc_01HX...". Optional because org-scoped credentials may not resolve a workspace at request time.

  - `PlatformAgentSessionCreated object`

    An agent session was created on the API platform.

    - `type: optional "platform_agent_session_created"`

      default: platform_agent_session_created

    - `actor: APIActor or UserActor or UnauthenticatedUserActor or 9 more`

      - `APIActor object`

        - `type: optional "api_actor"`

          default: api_actor

        - `api_key_id: string`

        - `ip_address: string`

        - `user_agent: string`

      - `UserActor object`

        - `type: optional "user_actor"`

          default: user_actor

        - `email_address: string`

          format: email

        - `ip_address: string`

        - `user_agent: string`

        - `user_id: string`

      - `UnauthenticatedUserActor object`

        - `type: optional "unauthenticated_user_actor"`

          default: unauthenticated_user_actor

        - `ip_address: string`

        - `user_agent: string`

        - `unauthenticated_email_address: optional string or null`

          format: email

      - `AnthropicActor object`

        - `type: optional "anthropic_actor"`

          default: anthropic_actor

        - `email_address: optional string or null`

          format: email

      - `SystemActor object`

        Automated background processing performed by Anthropic systems, acting
        without a user or customer credential.

        - `type: optional "system_actor"`

          default: system_actor

        - `service: optional string or null`

          Name of the automated process that performed the action, when known.

      - `AgentActor object`

        An agent acting under its own identity rather than a user's.

        - `type: optional "agent_actor"`

          default: agent_actor

        - `agent_id: string`

          The agent's ID, such as "cagt_01HX...".

      - `AdminAPIKeyActor object`

        - `type: optional "admin_api_key_actor"`

          default: admin_api_key_actor

        - `admin_api_key_id: string`

        - `ip_address: string`

        - `user_agent: string`

      - `ServiceAccountActor object`

        - `type: optional "service_account_actor"`

          default: service_account_actor

        - `ip_address: string`

        - `service_account_id: string`

        - `user_agent: string`

      - `ScimDirectorySyncActor object`

        - `type: optional "scim_directory_sync_actor"`

          default: scim_directory_sync_actor

        - `directory_id: string`

        - `workos_event_id: string`

        - `idp_connection_type: optional string or null`

      - `FederatedIdentityActor object`

        A federated external workload authenticated via a verified OIDC token.

        Carries the verified issuer, subject, and audience claims from the
        presented JWT.

        - `type: optional "federated_identity_actor"`

          default: federated_identity_actor

        - `issuer: string`

        - `subject: string`

        - `audience: optional array of string`

        - `ip_address: optional string or null`

        - `user_agent: optional string or null`

      - `FederatedActor object`

        An external identity asserted by a trusted provider — a cloud-provider
        gateway or a customer-registered federation issuer — acting without an
        Anthropic-provisioned account or service account.

        - `type: optional "federated_actor"`

          default: federated_actor

        - `provider: Aws or Azure or Gcp or Oidc`

          - `Aws object`

            Asserting party: the AWS account the organization is bound to.

            - `type: optional "aws"`

              default: aws

            - `account_id: string`

            - `signed_principal: string`

              The AWS-signed ARN of the IAM principal that requested the token.

          - `Azure object`

            Asserting party: the Azure subscription the organization is bound to.

            - `type: optional "azure"`

              default: azure

            - `subscription_id: string`

          - `Gcp object`

            Asserting party: the GCP project the organization is bound to.

            - `type: optional "gcp"`

              default: gcp

            - `project_number: string`

          - `Oidc object`

            Asserting party: a customer-registered OIDC federation issuer.

            - `type: optional "oidc"`

              default: oidc

            - `issuer: optional string or null`

              The federation issuer's URL. Null when the presented credential failed verification.

        - `ip_address: optional string or null`

        - `subject: optional string or null`

          The provider's verified identifier for the caller; its form depends on the provider.

        - `user_agent: optional string or null`

      - `AttestedDeviceActor object`

        An attested mobile device authenticated via Apple App Attest.

        - `type: optional "attested_device_actor"`

          default: attested_device_actor

        - `external_client_id: string`

        - `kid_hash: string`

        - `ip_address: optional string or null`

        - `user_agent: optional string or null`

    - `session_id: string`

      The agent session that was created, e.g. "session_01HX...".

    - `id: optional string`

      Unique identifier for the activity e.g. 'activity_abcd1234'

    - `created_at: optional string`

      When this activity occurred.

      format: date-time

    - `organization_id: optional string or null`

      Organization ID this activity is associated with

    - `organization_uuid: optional string or null`

      Organization UUID where the activity occurred. Null when the activity is not tied to an organization (for example, login and logout events or calls to the Compliance API).

    - `workspace_id: optional string or null`

      Tagged workspace ID, e.g. "wrkspc_01HX...". Optional because org-scoped credentials may not resolve a workspace at request time.

  - `PlatformAgentSessionDeleted object`

    An agent session was deleted from the API platform.

    - `type: optional "platform_agent_session_deleted"`

      default: platform_agent_session_deleted

    - `actor: APIActor or UserActor or UnauthenticatedUserActor or 9 more`

      - `APIActor object`

        - `type: optional "api_actor"`

          default: api_actor

        - `api_key_id: string`

        - `ip_address: string`

        - `user_agent: string`

      - `UserActor object`

        - `type: optional "user_actor"`

          default: user_actor

        - `email_address: string`

          format: email

        - `ip_address: string`

        - `user_agent: string`

        - `user_id: string`

      - `UnauthenticatedUserActor object`

        - `type: optional "unauthenticated_user_actor"`

          default: unauthenticated_user_actor

        - `ip_address: string`

        - `user_agent: string`

        - `unauthenticated_email_address: optional string or null`

          format: email

      - `AnthropicActor object`

        - `type: optional "anthropic_actor"`

          default: anthropic_actor

        - `email_address: optional string or null`

          format: email

      - `SystemActor object`

        Automated background processing performed by Anthropic systems, acting
        without a user or customer credential.

        - `type: optional "system_actor"`

          default: system_actor

        - `service: optional string or null`

          Name of the automated process that performed the action, when known.

      - `AgentActor object`

        An agent acting under its own identity rather than a user's.

        - `type: optional "agent_actor"`

          default: agent_actor

        - `agent_id: string`

          The agent's ID, such as "cagt_01HX...".

      - `AdminAPIKeyActor object`

        - `type: optional "admin_api_key_actor"`

          default: admin_api_key_actor

        - `admin_api_key_id: string`

        - `ip_address: string`

        - `user_agent: string`

      - `ServiceAccountActor object`

        - `type: optional "service_account_actor"`

          default: service_account_actor

        - `ip_address: string`

        - `service_account_id: string`

        - `user_agent: string`

      - `ScimDirectorySyncActor object`

        - `type: optional "scim_directory_sync_actor"`

          default: scim_directory_sync_actor

        - `directory_id: string`

        - `workos_event_id: string`

        - `idp_connection_type: optional string or null`

      - `FederatedIdentityActor object`

        A federated external workload authenticated via a verified OIDC token.

        Carries the verified issuer, subject, and audience claims from the
        presented JWT.

        - `type: optional "federated_identity_actor"`

          default: federated_identity_actor

        - `issuer: string`

        - `subject: string`

        - `audience: optional array of string`

        - `ip_address: optional string or null`

        - `user_agent: optional string or null`

      - `FederatedActor object`

        An external identity asserted by a trusted provider — a cloud-provider
        gateway or a customer-registered federation issuer — acting without an
        Anthropic-provisioned account or service account.

        - `type: optional "federated_actor"`

          default: federated_actor

        - `provider: Aws or Azure or Gcp or Oidc`

          - `Aws object`

            Asserting party: the AWS account the organization is bound to.

            - `type: optional "aws"`

              default: aws

            - `account_id: string`

            - `signed_principal: string`

              The AWS-signed ARN of the IAM principal that requested the token.

          - `Azure object`

            Asserting party: the Azure subscription the organization is bound to.

            - `type: optional "azure"`

              default: azure

            - `subscription_id: string`

          - `Gcp object`

            Asserting party: the GCP project the organization is bound to.

            - `type: optional "gcp"`

              default: gcp

            - `project_number: string`

          - `Oidc object`

            Asserting party: a customer-registered OIDC federation issuer.

            - `type: optional "oidc"`

              default: oidc

            - `issuer: optional string or null`

              The federation issuer's URL. Null when the presented credential failed verification.

        - `ip_address: optional string or null`

        - `subject: optional string or null`

          The provider's verified identifier for the caller; its form depends on the provider.

        - `user_agent: optional string or null`

      - `AttestedDeviceActor object`

        An attested mobile device authenticated via Apple App Attest.

        - `type: optional "attested_device_actor"`

          default: attested_device_actor

        - `external_client_id: string`

        - `kid_hash: string`

        - `ip_address: optional string or null`

        - `user_agent: optional string or null`

    - `session_id: string`

      The agent session that was deleted, e.g. "session_01HX...".

    - `id: optional string`

      Unique identifier for the activity e.g. 'activity_abcd1234'

    - `created_at: optional string`

      When this activity occurred.

      format: date-time

    - `organization_id: optional string or null`

      Organization ID this activity is associated with

    - `organization_uuid: optional string or null`

      Organization UUID where the activity occurred. Null when the activity is not tied to an organization (for example, login and logout events or calls to the Compliance API).

    - `workspace_id: optional string or null`

      Tagged workspace ID, e.g. "wrkspc_01HX...". Optional because org-scoped credentials may not resolve a workspace at request time.

  - `PlatformAgentSessionResourceAdded object`

    A resource was attached to an agent session.

    - `type: optional "platform_agent_session_resource_added"`

      default: platform_agent_session_resource_added

    - `actor: APIActor or UserActor or UnauthenticatedUserActor or 9 more`

      - `APIActor object`

        - `type: optional "api_actor"`

          default: api_actor

        - `api_key_id: string`

        - `ip_address: string`

        - `user_agent: string`

      - `UserActor object`

        - `type: optional "user_actor"`

          default: user_actor

        - `email_address: string`

          format: email

        - `ip_address: string`

        - `user_agent: string`

        - `user_id: string`

      - `UnauthenticatedUserActor object`

        - `type: optional "unauthenticated_user_actor"`

          default: unauthenticated_user_actor

        - `ip_address: string`

        - `user_agent: string`

        - `unauthenticated_email_address: optional string or null`

          format: email

      - `AnthropicActor object`

        - `type: optional "anthropic_actor"`

          default: anthropic_actor

        - `email_address: optional string or null`

          format: email

      - `SystemActor object`

        Automated background processing performed by Anthropic systems, acting
        without a user or customer credential.

        - `type: optional "system_actor"`

          default: system_actor

        - `service: optional string or null`

          Name of the automated process that performed the action, when known.

      - `AgentActor object`

        An agent acting under its own identity rather than a user's.

        - `type: optional "agent_actor"`

          default: agent_actor

        - `agent_id: string`

          The agent's ID, such as "cagt_01HX...".

      - `AdminAPIKeyActor object`

        - `type: optional "admin_api_key_actor"`

          default: admin_api_key_actor

        - `admin_api_key_id: string`

        - `ip_address: string`

        - `user_agent: string`

      - `ServiceAccountActor object`

        - `type: optional "service_account_actor"`

          default: service_account_actor

        - `ip_address: string`

        - `service_account_id: string`

        - `user_agent: string`

      - `ScimDirectorySyncActor object`

        - `type: optional "scim_directory_sync_actor"`

          default: scim_directory_sync_actor

        - `directory_id: string`

        - `workos_event_id: string`

        - `idp_connection_type: optional string or null`

      - `FederatedIdentityActor object`

        A federated external workload authenticated via a verified OIDC token.

        Carries the verified issuer, subject, and audience claims from the
        presented JWT.

        - `type: optional "federated_identity_actor"`

          default: federated_identity_actor

        - `issuer: string`

        - `subject: string`

        - `audience: optional array of string`

        - `ip_address: optional string or null`

        - `user_agent: optional string or null`

      - `FederatedActor object`

        An external identity asserted by a trusted provider — a cloud-provider
        gateway or a customer-registered federation issuer — acting without an
        Anthropic-provisioned account or service account.

        - `type: optional "federated_actor"`

          default: federated_actor

        - `provider: Aws or Azure or Gcp or Oidc`

          - `Aws object`

            Asserting party: the AWS account the organization is bound to.

            - `type: optional "aws"`

              default: aws

            - `account_id: string`

            - `signed_principal: string`

              The AWS-signed ARN of the IAM principal that requested the token.

          - `Azure object`

            Asserting party: the Azure subscription the organization is bound to.

            - `type: optional "azure"`

              default: azure

            - `subscription_id: string`

          - `Gcp object`

            Asserting party: the GCP project the organization is bound to.

            - `type: optional "gcp"`

              default: gcp

            - `project_number: string`

          - `Oidc object`

            Asserting party: a customer-registered OIDC federation issuer.

            - `type: optional "oidc"`

              default: oidc

            - `issuer: optional string or null`

              The federation issuer's URL. Null when the presented credential failed verification.

        - `ip_address: optional string or null`

        - `subject: optional string or null`

          The provider's verified identifier for the caller; its form depends on the provider.

        - `user_agent: optional string or null`

      - `AttestedDeviceActor object`

        An attested mobile device authenticated via Apple App Attest.

        - `type: optional "attested_device_actor"`

          default: attested_device_actor

        - `external_client_id: string`

        - `kid_hash: string`

        - `ip_address: optional string or null`

        - `user_agent: optional string or null`

    - `resource_id: string`

      The resource that was attached, e.g. "resource_01HX...".

    - `session_id: string`

      The agent session the resource was attached to, e.g. "session_01HX...".

    - `id: optional string`

      Unique identifier for the activity e.g. 'activity_abcd1234'

    - `created_at: optional string`

      When this activity occurred.

      format: date-time

    - `organization_id: optional string or null`

      Organization ID this activity is associated with

    - `organization_uuid: optional string or null`

      Organization UUID where the activity occurred. Null when the activity is not tied to an organization (for example, login and logout events or calls to the Compliance API).

    - `workspace_id: optional string or null`

      Tagged workspace ID, e.g. "wrkspc_01HX...". Optional because org-scoped credentials may not resolve a workspace at request time.

  - `PlatformAgentSessionResourceDeleted object`

    A resource attached to an agent session was removed.

    - `type: optional "platform_agent_session_resource_deleted"`

      default: platform_agent_session_resource_deleted

    - `actor: APIActor or UserActor or UnauthenticatedUserActor or 9 more`

      - `APIActor object`

        - `type: optional "api_actor"`

          default: api_actor

        - `api_key_id: string`

        - `ip_address: string`

        - `user_agent: string`

      - `UserActor object`

        - `type: optional "user_actor"`

          default: user_actor

        - `email_address: string`

          format: email

        - `ip_address: string`

        - `user_agent: string`

        - `user_id: string`

      - `UnauthenticatedUserActor object`

        - `type: optional "unauthenticated_user_actor"`

          default: unauthenticated_user_actor

        - `ip_address: string`

        - `user_agent: string`

        - `unauthenticated_email_address: optional string or null`

          format: email

      - `AnthropicActor object`

        - `type: optional "anthropic_actor"`

          default: anthropic_actor

        - `email_address: optional string or null`

          format: email

      - `SystemActor object`

        Automated background processing performed by Anthropic systems, acting
        without a user or customer credential.

        - `type: optional "system_actor"`

          default: system_actor

        - `service: optional string or null`

          Name of the automated process that performed the action, when known.

      - `AgentActor object`

        An agent acting under its own identity rather than a user's.

        - `type: optional "agent_actor"`

          default: agent_actor

        - `agent_id: string`

          The agent's ID, such as "cagt_01HX...".

      - `AdminAPIKeyActor object`

        - `type: optional "admin_api_key_actor"`

          default: admin_api_key_actor

        - `admin_api_key_id: string`

        - `ip_address: string`

        - `user_agent: string`

      - `ServiceAccountActor object`

        - `type: optional "service_account_actor"`

          default: service_account_actor

        - `ip_address: string`

        - `service_account_id: string`

        - `user_agent: string`

      - `ScimDirectorySyncActor object`

        - `type: optional "scim_directory_sync_actor"`

          default: scim_directory_sync_actor

        - `directory_id: string`

        - `workos_event_id: string`

        - `idp_connection_type: optional string or null`

      - `FederatedIdentityActor object`

        A federated external workload authenticated via a verified OIDC token.

        Carries the verified issuer, subject, and audience claims from the
        presented JWT.

        - `type: optional "federated_identity_actor"`

          default: federated_identity_actor

        - `issuer: string`

        - `subject: string`

        - `audience: optional array of string`

        - `ip_address: optional string or null`

        - `user_agent: optional string or null`

      - `FederatedActor object`

        An external identity asserted by a trusted provider — a cloud-provider
        gateway or a customer-registered federation issuer — acting without an
        Anthropic-provisioned account or service account.

        - `type: optional "federated_actor"`

          default: federated_actor

        - `provider: Aws or Azure or Gcp or Oidc`

          - `Aws object`

            Asserting party: the AWS account the organization is bound to.

            - `type: optional "aws"`

              default: aws

            - `account_id: string`

            - `signed_principal: string`

              The AWS-signed ARN of the IAM principal that requested the token.

          - `Azure object`

            Asserting party: the Azure subscription the organization is bound to.

            - `type: optional "azure"`

              default: azure

            - `subscription_id: string`

          - `Gcp object`

            Asserting party: the GCP project the organization is bound to.

            - `type: optional "gcp"`

              default: gcp

            - `project_number: string`

          - `Oidc object`

            Asserting party: a customer-registered OIDC federation issuer.

            - `type: optional "oidc"`

              default: oidc

            - `issuer: optional string or null`

              The federation issuer's URL. Null when the presented credential failed verification.

        - `ip_address: optional string or null`

        - `subject: optional string or null`

          The provider's verified identifier for the caller; its form depends on the provider.

        - `user_agent: optional string or null`

      - `AttestedDeviceActor object`

        An attested mobile device authenticated via Apple App Attest.

        - `type: optional "attested_device_actor"`

          default: attested_device_actor

        - `external_client_id: string`

        - `kid_hash: string`

        - `ip_address: optional string or null`

        - `user_agent: optional string or null`

    - `resource_id: string`

      The resource that was removed, e.g. "resource_01HX...".

    - `session_id: string`

      The agent session the resource belonged to, e.g. "session_01HX...".

    - `id: optional string`

      Unique identifier for the activity e.g. 'activity_abcd1234'

    - `created_at: optional string`

      When this activity occurred.

      format: date-time

    - `organization_id: optional string or null`

      Organization ID this activity is associated with

    - `organization_uuid: optional string or null`

      Organization UUID where the activity occurred. Null when the activity is not tied to an organization (for example, login and logout events or calls to the Compliance API).

    - `workspace_id: optional string or null`

      Tagged workspace ID, e.g. "wrkspc_01HX...". Optional because org-scoped credentials may not resolve a workspace at request time.

  - `PlatformAgentSessionResourceUpdated object`

    A resource attached to an agent session was updated.

    - `type: optional "platform_agent_session_resource_updated"`

      default: platform_agent_session_resource_updated

    - `actor: APIActor or UserActor or UnauthenticatedUserActor or 9 more`

      - `APIActor object`

        - `type: optional "api_actor"`

          default: api_actor

        - `api_key_id: string`

        - `ip_address: string`

        - `user_agent: string`

      - `UserActor object`

        - `type: optional "user_actor"`

          default: user_actor

        - `email_address: string`

          format: email

        - `ip_address: string`

        - `user_agent: string`

        - `user_id: string`

      - `UnauthenticatedUserActor object`

        - `type: optional "unauthenticated_user_actor"`

          default: unauthenticated_user_actor

        - `ip_address: string`

        - `user_agent: string`

        - `unauthenticated_email_address: optional string or null`

          format: email

      - `AnthropicActor object`

        - `type: optional "anthropic_actor"`

          default: anthropic_actor

        - `email_address: optional string or null`

          format: email

      - `SystemActor object`

        Automated background processing performed by Anthropic systems, acting
        without a user or customer credential.

        - `type: optional "system_actor"`

          default: system_actor

        - `service: optional string or null`

          Name of the automated process that performed the action, when known.

      - `AgentActor object`

        An agent acting under its own identity rather than a user's.

        - `type: optional "agent_actor"`

          default: agent_actor

        - `agent_id: string`

          The agent's ID, such as "cagt_01HX...".

      - `AdminAPIKeyActor object`

        - `type: optional "admin_api_key_actor"`

          default: admin_api_key_actor

        - `admin_api_key_id: string`

        - `ip_address: string`

        - `user_agent: string`

      - `ServiceAccountActor object`

        - `type: optional "service_account_actor"`

          default: service_account_actor

        - `ip_address: string`

        - `service_account_id: string`

        - `user_agent: string`

      - `ScimDirectorySyncActor object`

        - `type: optional "scim_directory_sync_actor"`

          default: scim_directory_sync_actor

        - `directory_id: string`

        - `workos_event_id: string`

        - `idp_connection_type: optional string or null`

      - `FederatedIdentityActor object`

        A federated external workload authenticated via a verified OIDC token.

        Carries the verified issuer, subject, and audience claims from the
        presented JWT.

        - `type: optional "federated_identity_actor"`

          default: federated_identity_actor

        - `issuer: string`

        - `subject: string`

        - `audience: optional array of string`

        - `ip_address: optional string or null`

        - `user_agent: optional string or null`

      - `FederatedActor object`

        An external identity asserted by a trusted provider — a cloud-provider
        gateway or a customer-registered federation issuer — acting without an
        Anthropic-provisioned account or service account.

        - `type: optional "federated_actor"`

          default: federated_actor

        - `provider: Aws or Azure or Gcp or Oidc`

          - `Aws object`

            Asserting party: the AWS account the organization is bound to.

            - `type: optional "aws"`

              default: aws

            - `account_id: string`

            - `signed_principal: string`

              The AWS-signed ARN of the IAM principal that requested the token.

          - `Azure object`

            Asserting party: the Azure subscription the organization is bound to.

            - `type: optional "azure"`

              default: azure

            - `subscription_id: string`

          - `Gcp object`

            Asserting party: the GCP project the organization is bound to.

            - `type: optional "gcp"`

              default: gcp

            - `project_number: string`

          - `Oidc object`

            Asserting party: a customer-registered OIDC federation issuer.

            - `type: optional "oidc"`

              default: oidc

            - `issuer: optional string or null`

              The federation issuer's URL. Null when the presented credential failed verification.

        - `ip_address: optional string or null`

        - `subject: optional string or null`

          The provider's verified identifier for the caller; its form depends on the provider.

        - `user_agent: optional string or null`

      - `AttestedDeviceActor object`

        An attested mobile device authenticated via Apple App Attest.

        - `type: optional "attested_device_actor"`

          default: attested_device_actor

        - `external_client_id: string`

        - `kid_hash: string`

        - `ip_address: optional string or null`

        - `user_agent: optional string or null`

    - `resource_id: string`

      The resource that was updated, e.g. "resource_01HX...".

    - `session_id: string`

      The agent session the resource belongs to, e.g. "session_01HX...".

    - `id: optional string`

      Unique identifier for the activity e.g. 'activity_abcd1234'

    - `created_at: optional string`

      When this activity occurred.

      format: date-time

    - `organization_id: optional string or null`

      Organization ID this activity is associated with

    - `organization_uuid: optional string or null`

      Organization UUID where the activity occurred. Null when the activity is not tied to an organization (for example, login and logout events or calls to the Compliance API).

    - `workspace_id: optional string or null`

      Tagged workspace ID, e.g. "wrkspc_01HX...". Optional because org-scoped credentials may not resolve a workspace at request time.

  - `PlatformAgentSessionThreadArchived object`

    A thread within an agent session was archived.

    - `type: optional "platform_agent_session_thread_archived"`

      default: platform_agent_session_thread_archived

    - `actor: APIActor or UserActor or UnauthenticatedUserActor or 9 more`

      - `APIActor object`

        - `type: optional "api_actor"`

          default: api_actor

        - `api_key_id: string`

        - `ip_address: string`

        - `user_agent: string`

      - `UserActor object`

        - `type: optional "user_actor"`

          default: user_actor

        - `email_address: string`

          format: email

        - `ip_address: string`

        - `user_agent: string`

        - `user_id: string`

      - `UnauthenticatedUserActor object`

        - `type: optional "unauthenticated_user_actor"`

          default: unauthenticated_user_actor

        - `ip_address: string`

        - `user_agent: string`

        - `unauthenticated_email_address: optional string or null`

          format: email

      - `AnthropicActor object`

        - `type: optional "anthropic_actor"`

          default: anthropic_actor

        - `email_address: optional string or null`

          format: email

      - `SystemActor object`

        Automated background processing performed by Anthropic systems, acting
        without a user or customer credential.

        - `type: optional "system_actor"`

          default: system_actor

        - `service: optional string or null`

          Name of the automated process that performed the action, when known.

      - `AgentActor object`

        An agent acting under its own identity rather than a user's.

        - `type: optional "agent_actor"`

          default: agent_actor

        - `agent_id: string`

          The agent's ID, such as "cagt_01HX...".

      - `AdminAPIKeyActor object`

        - `type: optional "admin_api_key_actor"`

          default: admin_api_key_actor

        - `admin_api_key_id: string`

        - `ip_address: string`

        - `user_agent: string`

      - `ServiceAccountActor object`

        - `type: optional "service_account_actor"`

          default: service_account_actor

        - `ip_address: string`

        - `service_account_id: string`

        - `user_agent: string`

      - `ScimDirectorySyncActor object`

        - `type: optional "scim_directory_sync_actor"`

          default: scim_directory_sync_actor

        - `directory_id: string`

        - `workos_event_id: string`

        - `idp_connection_type: optional string or null`

      - `FederatedIdentityActor object`

        A federated external workload authenticated via a verified OIDC token.

        Carries the verified issuer, subject, and audience claims from the
        presented JWT.

        - `type: optional "federated_identity_actor"`

          default: federated_identity_actor

        - `issuer: string`

        - `subject: string`

        - `audience: optional array of string`

        - `ip_address: optional string or null`

        - `user_agent: optional string or null`

      - `FederatedActor object`

        An external identity asserted by a trusted provider — a cloud-provider
        gateway or a customer-registered federation issuer — acting without an
        Anthropic-provisioned account or service account.

        - `type: optional "federated_actor"`

          default: federated_actor

        - `provider: Aws or Azure or Gcp or Oidc`

          - `Aws object`

            Asserting party: the AWS account the organization is bound to.

            - `type: optional "aws"`

              default: aws

            - `account_id: string`

            - `signed_principal: string`

              The AWS-signed ARN of the IAM principal that requested the token.

          - `Azure object`

            Asserting party: the Azure subscription the organization is bound to.

            - `type: optional "azure"`

              default: azure

            - `subscription_id: string`

          - `Gcp object`

            Asserting party: the GCP project the organization is bound to.

            - `type: optional "gcp"`

              default: gcp

            - `project_number: string`

          - `Oidc object`

            Asserting party: a customer-registered OIDC federation issuer.

            - `type: optional "oidc"`

              default: oidc

            - `issuer: optional string or null`

              The federation issuer's URL. Null when the presented credential failed verification.

        - `ip_address: optional string or null`

        - `subject: optional string or null`

          The provider's verified identifier for the caller; its form depends on the provider.

        - `user_agent: optional string or null`

      - `AttestedDeviceActor object`

        An attested mobile device authenticated via Apple App Attest.

        - `type: optional "attested_device_actor"`

          default: attested_device_actor

        - `external_client_id: string`

        - `kid_hash: string`

        - `ip_address: optional string or null`

        - `user_agent: optional string or null`

    - `session_id: string`

      The agent session the thread belongs to, e.g. "session_01HX...".

    - `thread_id: string`

      The thread that was archived, e.g. "thread_01HX...".

    - `id: optional string`

      Unique identifier for the activity e.g. 'activity_abcd1234'

    - `created_at: optional string`

      When this activity occurred.

      format: date-time

    - `organization_id: optional string or null`

      Organization ID this activity is associated with

    - `organization_uuid: optional string or null`

      Organization UUID where the activity occurred. Null when the activity is not tied to an organization (for example, login and logout events or calls to the Compliance API).

    - `workspace_id: optional string or null`

      Tagged workspace ID, e.g. "wrkspc_01HX...". Optional because org-scoped credentials may not resolve a workspace at request time.

  - `PlatformAgentSessionUpdated object`

    An agent session was updated on the API platform.

    - `type: optional "platform_agent_session_updated"`

      default: platform_agent_session_updated

    - `actor: APIActor or UserActor or UnauthenticatedUserActor or 9 more`

      - `APIActor object`

        - `type: optional "api_actor"`

          default: api_actor

        - `api_key_id: string`

        - `ip_address: string`

        - `user_agent: string`

      - `UserActor object`

        - `type: optional "user_actor"`

          default: user_actor

        - `email_address: string`

          format: email

        - `ip_address: string`

        - `user_agent: string`

        - `user_id: string`

      - `UnauthenticatedUserActor object`

        - `type: optional "unauthenticated_user_actor"`

          default: unauthenticated_user_actor

        - `ip_address: string`

        - `user_agent: string`

        - `unauthenticated_email_address: optional string or null`

          format: email

      - `AnthropicActor object`

        - `type: optional "anthropic_actor"`

          default: anthropic_actor

        - `email_address: optional string or null`

          format: email

      - `SystemActor object`

        Automated background processing performed by Anthropic systems, acting
        without a user or customer credential.

        - `type: optional "system_actor"`

          default: system_actor

        - `service: optional string or null`

          Name of the automated process that performed the action, when known.

      - `AgentActor object`

        An agent acting under its own identity rather than a user's.

        - `type: optional "agent_actor"`

          default: agent_actor

        - `agent_id: string`

          The agent's ID, such as "cagt_01HX...".

      - `AdminAPIKeyActor object`

        - `type: optional "admin_api_key_actor"`

          default: admin_api_key_actor

        - `admin_api_key_id: string`

        - `ip_address: string`

        - `user_agent: string`

      - `ServiceAccountActor object`

        - `type: optional "service_account_actor"`

          default: service_account_actor

        - `ip_address: string`

        - `service_account_id: string`

        - `user_agent: string`

      - `ScimDirectorySyncActor object`

        - `type: optional "scim_directory_sync_actor"`

          default: scim_directory_sync_actor

        - `directory_id: string`

        - `workos_event_id: string`

        - `idp_connection_type: optional string or null`

      - `FederatedIdentityActor object`

        A federated external workload authenticated via a verified OIDC token.

        Carries the verified issuer, subject, and audience claims from the
        presented JWT.

        - `type: optional "federated_identity_actor"`

          default: federated_identity_actor

        - `issuer: string`

        - `subject: string`

        - `audience: optional array of string`

        - `ip_address: optional string or null`

        - `user_agent: optional string or null`

      - `FederatedActor object`

        An external identity asserted by a trusted provider — a cloud-provider
        gateway or a customer-registered federation issuer — acting without an
        Anthropic-provisioned account or service account.

        - `type: optional "federated_actor"`

          default: federated_actor

        - `provider: Aws or Azure or Gcp or Oidc`

          - `Aws object`

            Asserting party: the AWS account the organization is bound to.

            - `type: optional "aws"`

              default: aws

            - `account_id: string`

            - `signed_principal: string`

              The AWS-signed ARN of the IAM principal that requested the token.

          - `Azure object`

            Asserting party: the Azure subscription the organization is bound to.

            - `type: optional "azure"`

              default: azure

            - `subscription_id: string`

          - `Gcp object`

            Asserting party: the GCP project the organization is bound to.

            - `type: optional "gcp"`

              default: gcp

            - `project_number: string`

          - `Oidc object`

            Asserting party: a customer-registered OIDC federation issuer.

            - `type: optional "oidc"`

              default: oidc

            - `issuer: optional string or null`

              The federation issuer's URL. Null when the presented credential failed verification.

        - `ip_address: optional string or null`

        - `subject: optional string or null`

          The provider's verified identifier for the caller; its form depends on the provider.

        - `user_agent: optional string or null`

      - `AttestedDeviceActor object`

        An attested mobile device authenticated via Apple App Attest.

        - `type: optional "attested_device_actor"`

          default: attested_device_actor

        - `external_client_id: string`

        - `kid_hash: string`

        - `ip_address: optional string or null`

        - `user_agent: optional string or null`

    - `session_id: string`

      The agent session that was updated, e.g. "session_01HX...".

    - `id: optional string`

      Unique identifier for the activity e.g. 'activity_abcd1234'

    - `created_at: optional string`

      When this activity occurred.

      format: date-time

    - `organization_id: optional string or null`

      Organization ID this activity is associated with

    - `organization_uuid: optional string or null`

      Organization UUID where the activity occurred. Null when the activity is not tied to an organization (for example, login and logout events or calls to the Compliance API).

    - `workspace_id: optional string or null`

      Tagged workspace ID, e.g. "wrkspc_01HX...". Optional because org-scoped credentials may not resolve a workspace at request time.

  - `PlatformAgentUpdated object`

    An agent was updated on the API platform.

    - `type: optional "platform_agent_updated"`

      default: platform_agent_updated

    - `actor: APIActor or UserActor or UnauthenticatedUserActor or 9 more`

      - `APIActor object`

        - `type: optional "api_actor"`

          default: api_actor

        - `api_key_id: string`

        - `ip_address: string`

        - `user_agent: string`

      - `UserActor object`

        - `type: optional "user_actor"`

          default: user_actor

        - `email_address: string`

          format: email

        - `ip_address: string`

        - `user_agent: string`

        - `user_id: string`

      - `UnauthenticatedUserActor object`

        - `type: optional "unauthenticated_user_actor"`

          default: unauthenticated_user_actor

        - `ip_address: string`

        - `user_agent: string`

        - `unauthenticated_email_address: optional string or null`

          format: email

      - `AnthropicActor object`

        - `type: optional "anthropic_actor"`

          default: anthropic_actor

        - `email_address: optional string or null`

          format: email

      - `SystemActor object`

        Automated background processing performed by Anthropic systems, acting
        without a user or customer credential.

        - `type: optional "system_actor"`

          default: system_actor

        - `service: optional string or null`

          Name of the automated process that performed the action, when known.

      - `AgentActor object`

        An agent acting under its own identity rather than a user's.

        - `type: optional "agent_actor"`

          default: agent_actor

        - `agent_id: string`

          The agent's ID, such as "cagt_01HX...".

      - `AdminAPIKeyActor object`

        - `type: optional "admin_api_key_actor"`

          default: admin_api_key_actor

        - `admin_api_key_id: string`

        - `ip_address: string`

        - `user_agent: string`

      - `ServiceAccountActor object`

        - `type: optional "service_account_actor"`

          default: service_account_actor

        - `ip_address: string`

        - `service_account_id: string`

        - `user_agent: string`

      - `ScimDirectorySyncActor object`

        - `type: optional "scim_directory_sync_actor"`

          default: scim_directory_sync_actor

        - `directory_id: string`

        - `workos_event_id: string`

        - `idp_connection_type: optional string or null`

      - `FederatedIdentityActor object`

        A federated external workload authenticated via a verified OIDC token.

        Carries the verified issuer, subject, and audience claims from the
        presented JWT.

        - `type: optional "federated_identity_actor"`

          default: federated_identity_actor

        - `issuer: string`

        - `subject: string`

        - `audience: optional array of string`

        - `ip_address: optional string or null`

        - `user_agent: optional string or null`

      - `FederatedActor object`

        An external identity asserted by a trusted provider — a cloud-provider
        gateway or a customer-registered federation issuer — acting without an
        Anthropic-provisioned account or service account.

        - `type: optional "federated_actor"`

          default: federated_actor

        - `provider: Aws or Azure or Gcp or Oidc`

          - `Aws object`

            Asserting party: the AWS account the organization is bound to.

            - `type: optional "aws"`

              default: aws

            - `account_id: string`

            - `signed_principal: string`

              The AWS-signed ARN of the IAM principal that requested the token.

          - `Azure object`

            Asserting party: the Azure subscription the organization is bound to.

            - `type: optional "azure"`

              default: azure

            - `subscription_id: string`

          - `Gcp object`

            Asserting party: the GCP project the organization is bound to.

            - `type: optional "gcp"`

              default: gcp

            - `project_number: string`

          - `Oidc object`

            Asserting party: a customer-registered OIDC federation issuer.

            - `type: optional "oidc"`

              default: oidc

            - `issuer: optional string or null`

              The federation issuer's URL. Null when the presented credential failed verification.

        - `ip_address: optional string or null`

        - `subject: optional string or null`

          The provider's verified identifier for the caller; its form depends on the provider.

        - `user_agent: optional string or null`

      - `AttestedDeviceActor object`

        An attested mobile device authenticated via Apple App Attest.

        - `type: optional "attested_device_actor"`

          default: attested_device_actor

        - `external_client_id: string`

        - `kid_hash: string`

        - `ip_address: optional string or null`

        - `user_agent: optional string or null`

    - `agent_id: string`

      The agent that was updated, e.g. "agent_01HX...".

    - `id: optional string`

      Unique identifier for the activity e.g. 'activity_abcd1234'

    - `created_at: optional string`

      When this activity occurred.

      format: date-time

    - `organization_id: optional string or null`

      Organization ID this activity is associated with

    - `organization_uuid: optional string or null`

      Organization UUID where the activity occurred. Null when the activity is not tied to an organization (for example, login and logout events or calls to the Compliance API).

    - `workspace_id: optional string or null`

      Tagged workspace ID, e.g. "wrkspc_01HX...". Optional because org-scoped credentials may not resolve a workspace at request time.

  - `PlatformAPIKeyCreated object`

    An API key was created.

    - `type: optional "platform_api_key_created"`

      default: platform_api_key_created

    - `actor: APIActor or UserActor or UnauthenticatedUserActor or 9 more`

      - `APIActor object`

        - `type: optional "api_actor"`

          default: api_actor

        - `api_key_id: string`

        - `ip_address: string`

        - `user_agent: string`

      - `UserActor object`

        - `type: optional "user_actor"`

          default: user_actor

        - `email_address: string`

          format: email

        - `ip_address: string`

        - `user_agent: string`

        - `user_id: string`

      - `UnauthenticatedUserActor object`

        - `type: optional "unauthenticated_user_actor"`

          default: unauthenticated_user_actor

        - `ip_address: string`

        - `user_agent: string`

        - `unauthenticated_email_address: optional string or null`

          format: email

      - `AnthropicActor object`

        - `type: optional "anthropic_actor"`

          default: anthropic_actor

        - `email_address: optional string or null`

          format: email

      - `SystemActor object`

        Automated background processing performed by Anthropic systems, acting
        without a user or customer credential.

        - `type: optional "system_actor"`

          default: system_actor

        - `service: optional string or null`

          Name of the automated process that performed the action, when known.

      - `AgentActor object`

        An agent acting under its own identity rather than a user's.

        - `type: optional "agent_actor"`

          default: agent_actor

        - `agent_id: string`

          The agent's ID, such as "cagt_01HX...".

      - `AdminAPIKeyActor object`

        - `type: optional "admin_api_key_actor"`

          default: admin_api_key_actor

        - `admin_api_key_id: string`

        - `ip_address: string`

        - `user_agent: string`

      - `ServiceAccountActor object`

        - `type: optional "service_account_actor"`

          default: service_account_actor

        - `ip_address: string`

        - `service_account_id: string`

        - `user_agent: string`

      - `ScimDirectorySyncActor object`

        - `type: optional "scim_directory_sync_actor"`

          default: scim_directory_sync_actor

        - `directory_id: string`

        - `workos_event_id: string`

        - `idp_connection_type: optional string or null`

      - `FederatedIdentityActor object`

        A federated external workload authenticated via a verified OIDC token.

        Carries the verified issuer, subject, and audience claims from the
        presented JWT.

        - `type: optional "federated_identity_actor"`

          default: federated_identity_actor

        - `issuer: string`

        - `subject: string`

        - `audience: optional array of string`

        - `ip_address: optional string or null`

        - `user_agent: optional string or null`

      - `FederatedActor object`

        An external identity asserted by a trusted provider — a cloud-provider
        gateway or a customer-registered federation issuer — acting without an
        Anthropic-provisioned account or service account.

        - `type: optional "federated_actor"`

          default: federated_actor

        - `provider: Aws or Azure or Gcp or Oidc`

          - `Aws object`

            Asserting party: the AWS account the organization is bound to.

            - `type: optional "aws"`

              default: aws

            - `account_id: string`

            - `signed_principal: string`

              The AWS-signed ARN of the IAM principal that requested the token.

          - `Azure object`

            Asserting party: the Azure subscription the organization is bound to.

            - `type: optional "azure"`

              default: azure

            - `subscription_id: string`

          - `Gcp object`

            Asserting party: the GCP project the organization is bound to.

            - `type: optional "gcp"`

              default: gcp

            - `project_number: string`

          - `Oidc object`

            Asserting party: a customer-registered OIDC federation issuer.

            - `type: optional "oidc"`

              default: oidc

            - `issuer: optional string or null`

              The federation issuer's URL. Null when the presented credential failed verification.

        - `ip_address: optional string or null`

        - `subject: optional string or null`

          The provider's verified identifier for the caller; its form depends on the provider.

        - `user_agent: optional string or null`

      - `AttestedDeviceActor object`

        An attested mobile device authenticated via Apple App Attest.

        - `type: optional "attested_device_actor"`

          default: attested_device_actor

        - `external_client_id: string`

        - `kid_hash: string`

        - `ip_address: optional string or null`

        - `user_agent: optional string or null`

    - `api_key_id: string`

      Tagged ID of the created API key

    - `id: optional string`

      Unique identifier for the activity e.g. 'activity_abcd1234'

    - `created_at: optional string`

      When this activity occurred.

      format: date-time

    - `organization_id: optional string or null`

      Organization ID this activity is associated with

    - `organization_uuid: optional string or null`

      Organization UUID where the activity occurred. Null when the activity is not tied to an organization (for example, login and logout events or calls to the Compliance API).

    - `principal_id: optional string or null`

      For an identity-linked API key, the tagged ID of the user (e.g. "user_01HX...") or service account (e.g. "svac_01HX...") the key acts as. Absent for keys not linked to an identity.

    - `principal_type: optional "service_account" or "unspecified" or "user" or null`

      For an identity-linked API key, the kind of identity the key acts as: "user" or "service_account". Absent for keys not linked to an identity.

      - `"service_account"`

      - `"unspecified"`

      - `"user"`

    - `scope: optional Organization or Workspace or null`

      Where the API key belongs: one workspace (`{"type": "workspace", "workspace_id": "wrkspc_..."}`, with the workspace's ID even when it is the organization's default workspace), or the whole organization (`{"type": "organization"}`) for an identity-linked API key that has no workspace. May be absent on activities recorded before this field was introduced.

      - `Organization object`

        The API key belongs to the whole organization and has no workspace.

        - `type: optional "organization"`

          default: organization

      - `Workspace object`

        The API key belongs to one workspace.

        - `type: optional "workspace"`

          default: workspace

        - `workspace_id: string`

          Tagged ID of the workspace the API key belongs to, including when that is the organization's default workspace.

  - `PlatformAPIKeyUpdated object`

    An API key was updated.

    - `type: optional "platform_api_key_updated"`

      default: platform_api_key_updated

    - `actor: APIActor or UserActor or UnauthenticatedUserActor or 9 more`

      - `APIActor object`

        - `type: optional "api_actor"`

          default: api_actor

        - `api_key_id: string`

        - `ip_address: string`

        - `user_agent: string`

      - `UserActor object`

        - `type: optional "user_actor"`

          default: user_actor

        - `email_address: string`

          format: email

        - `ip_address: string`

        - `user_agent: string`

        - `user_id: string`

      - `UnauthenticatedUserActor object`

        - `type: optional "unauthenticated_user_actor"`

          default: unauthenticated_user_actor

        - `ip_address: string`

        - `user_agent: string`

        - `unauthenticated_email_address: optional string or null`

          format: email

      - `AnthropicActor object`

        - `type: optional "anthropic_actor"`

          default: anthropic_actor

        - `email_address: optional string or null`

          format: email

      - `SystemActor object`

        Automated background processing performed by Anthropic systems, acting
        without a user or customer credential.

        - `type: optional "system_actor"`

          default: system_actor

        - `service: optional string or null`

          Name of the automated process that performed the action, when known.

      - `AgentActor object`

        An agent acting under its own identity rather than a user's.

        - `type: optional "agent_actor"`

          default: agent_actor

        - `agent_id: string`

          The agent's ID, such as "cagt_01HX...".

      - `AdminAPIKeyActor object`

        - `type: optional "admin_api_key_actor"`

          default: admin_api_key_actor

        - `admin_api_key_id: string`

        - `ip_address: string`

        - `user_agent: string`

      - `ServiceAccountActor object`

        - `type: optional "service_account_actor"`

          default: service_account_actor

        - `ip_address: string`

        - `service_account_id: string`

        - `user_agent: string`

      - `ScimDirectorySyncActor object`

        - `type: optional "scim_directory_sync_actor"`

          default: scim_directory_sync_actor

        - `directory_id: string`

        - `workos_event_id: string`

        - `idp_connection_type: optional string or null`

      - `FederatedIdentityActor object`

        A federated external workload authenticated via a verified OIDC token.

        Carries the verified issuer, subject, and audience claims from the
        presented JWT.

        - `type: optional "federated_identity_actor"`

          default: federated_identity_actor

        - `issuer: string`

        - `subject: string`

        - `audience: optional array of string`

        - `ip_address: optional string or null`

        - `user_agent: optional string or null`

      - `FederatedActor object`

        An external identity asserted by a trusted provider — a cloud-provider
        gateway or a customer-registered federation issuer — acting without an
        Anthropic-provisioned account or service account.

        - `type: optional "federated_actor"`

          default: federated_actor

        - `provider: Aws or Azure or Gcp or Oidc`

          - `Aws object`

            Asserting party: the AWS account the organization is bound to.

            - `type: optional "aws"`

              default: aws

            - `account_id: string`

            - `signed_principal: string`

              The AWS-signed ARN of the IAM principal that requested the token.

          - `Azure object`

            Asserting party: the Azure subscription the organization is bound to.

            - `type: optional "azure"`

              default: azure

            - `subscription_id: string`

          - `Gcp object`

            Asserting party: the GCP project the organization is bound to.

            - `type: optional "gcp"`

              default: gcp

            - `project_number: string`

          - `Oidc object`

            Asserting party: a customer-registered OIDC federation issuer.

            - `type: optional "oidc"`

              default: oidc

            - `issuer: optional string or null`

              The federation issuer's URL. Null when the presented credential failed verification.

        - `ip_address: optional string or null`

        - `subject: optional string or null`

          The provider's verified identifier for the caller; its form depends on the provider.

        - `user_agent: optional string or null`

      - `AttestedDeviceActor object`

        An attested mobile device authenticated via Apple App Attest.

        - `type: optional "attested_device_actor"`

          default: attested_device_actor

        - `external_client_id: string`

        - `kid_hash: string`

        - `ip_address: optional string or null`

        - `user_agent: optional string or null`

    - `api_key_id: string`

      Tagged ID of the updated API key

    - `id: optional string`

      Unique identifier for the activity e.g. 'activity_abcd1234'

    - `created_at: optional string`

      When this activity occurred.

      format: date-time

    - `organization_id: optional string or null`

      Organization ID this activity is associated with

    - `organization_uuid: optional string or null`

      Organization UUID where the activity occurred. Null when the activity is not tied to an organization (for example, login and logout events or calls to the Compliance API).

    - `updates: optional array of object`

      The field-level changes applied in this update

      - `type: "name" or "status" or "unspecified" or "workspace"`

        The API key field that changed

        - `"name"`

        - `"status"`

        - `"unspecified"`

        - `"workspace"`

      - `current_value: string`

        Field value immediately after this change

      - `previous_value: string`

        Field value immediately before this change

  - `PlatformAppAttestAuthentication object`

    An attested mobile device attempted to exchange an Apple App Attest assertion for Anthropic API credentials.

    - `type: optional "platform_app_attest_authentication"`

      default: platform_app_attest_authentication

    - `actor: APIActor or UserActor or UnauthenticatedUserActor or 9 more`

      - `APIActor object`

        - `type: optional "api_actor"`

          default: api_actor

        - `api_key_id: string`

        - `ip_address: string`

        - `user_agent: string`

      - `UserActor object`

        - `type: optional "user_actor"`

          default: user_actor

        - `email_address: string`

          format: email

        - `ip_address: string`

        - `user_agent: string`

        - `user_id: string`

      - `UnauthenticatedUserActor object`

        - `type: optional "unauthenticated_user_actor"`

          default: unauthenticated_user_actor

        - `ip_address: string`

        - `user_agent: string`

        - `unauthenticated_email_address: optional string or null`

          format: email

      - `AnthropicActor object`

        - `type: optional "anthropic_actor"`

          default: anthropic_actor

        - `email_address: optional string or null`

          format: email

      - `SystemActor object`

        Automated background processing performed by Anthropic systems, acting
        without a user or customer credential.

        - `type: optional "system_actor"`

          default: system_actor

        - `service: optional string or null`

          Name of the automated process that performed the action, when known.

      - `AgentActor object`

        An agent acting under its own identity rather than a user's.

        - `type: optional "agent_actor"`

          default: agent_actor

        - `agent_id: string`

          The agent's ID, such as "cagt_01HX...".

      - `AdminAPIKeyActor object`

        - `type: optional "admin_api_key_actor"`

          default: admin_api_key_actor

        - `admin_api_key_id: string`

        - `ip_address: string`

        - `user_agent: string`

      - `ServiceAccountActor object`

        - `type: optional "service_account_actor"`

          default: service_account_actor

        - `ip_address: string`

        - `service_account_id: string`

        - `user_agent: string`

      - `ScimDirectorySyncActor object`

        - `type: optional "scim_directory_sync_actor"`

          default: scim_directory_sync_actor

        - `directory_id: string`

        - `workos_event_id: string`

        - `idp_connection_type: optional string or null`

      - `FederatedIdentityActor object`

        A federated external workload authenticated via a verified OIDC token.

        Carries the verified issuer, subject, and audience claims from the
        presented JWT.

        - `type: optional "federated_identity_actor"`

          default: federated_identity_actor

        - `issuer: string`

        - `subject: string`

        - `audience: optional array of string`

        - `ip_address: optional string or null`

        - `user_agent: optional string or null`

      - `FederatedActor object`

        An external identity asserted by a trusted provider — a cloud-provider
        gateway or a customer-registered federation issuer — acting without an
        Anthropic-provisioned account or service account.

        - `type: optional "federated_actor"`

          default: federated_actor

        - `provider: Aws or Azure or Gcp or Oidc`

          - `Aws object`

            Asserting party: the AWS account the organization is bound to.

            - `type: optional "aws"`

              default: aws

            - `account_id: string`

            - `signed_principal: string`

              The AWS-signed ARN of the IAM principal that requested the token.

          - `Azure object`

            Asserting party: the Azure subscription the organization is bound to.

            - `type: optional "azure"`

              default: azure

            - `subscription_id: string`

          - `Gcp object`

            Asserting party: the GCP project the organization is bound to.

            - `type: optional "gcp"`

              default: gcp

            - `project_number: string`

          - `Oidc object`

            Asserting party: a customer-registered OIDC federation issuer.

            - `type: optional "oidc"`

              default: oidc

            - `issuer: optional string or null`

              The federation issuer's URL. Null when the presented credential failed verification.

        - `ip_address: optional string or null`

        - `subject: optional string or null`

          The provider's verified identifier for the caller; its form depends on the provider.

        - `user_agent: optional string or null`

      - `AttestedDeviceActor object`

        An attested mobile device authenticated via Apple App Attest.

        - `type: optional "attested_device_actor"`

          default: attested_device_actor

        - `external_client_id: string`

        - `kid_hash: string`

        - `ip_address: optional string or null`

        - `user_agent: optional string or null`

    - `id: optional string`

      Unique identifier for the activity e.g. 'activity_abcd1234'

    - `created_at: optional string`

      When this activity occurred.

      format: date-time

    - `event_data: optional object or null`

      Details of the authentication attempt.

      - `external_client_id: optional string or null`

        The registered external client the device presented, e.g. "clid_01HXZ4J2N8K5P7R9T3V6W1Y4M0".

      - `kid_hash: optional string or null`

        A truncated hash of the device's attested key identifier.

      - `workspace_id: optional string or null`

        The tagged ID of the workspace the minted token is bound to.

    - `organization_id: optional string or null`

      Organization ID this activity is associated with

    - `organization_uuid: optional string or null`

      Organization UUID where the activity occurred. Null when the activity is not tied to an organization (for example, login and logout events or calls to the Compliance API).

    - `request_id: optional string or null`

      The Anthropic API request identifier for correlation.

    - `status: optional object or null`

      The outcome of the token exchange.

      - `outcome: string`

        Whether the token exchange succeeded or was denied.

      - `reason: optional string or null`

        A short reason code when the exchange did not succeed.

  - `PlatformBillingUpgradedToPrepaid object`

    The organization's API billing was upgraded to the prepaid plan.

    - `type: optional "platform_billing_upgraded_to_prepaid"`

      default: platform_billing_upgraded_to_prepaid

    - `actor: APIActor or UserActor or UnauthenticatedUserActor or 9 more`

      - `APIActor object`

        - `type: optional "api_actor"`

          default: api_actor

        - `api_key_id: string`

        - `ip_address: string`

        - `user_agent: string`

      - `UserActor object`

        - `type: optional "user_actor"`

          default: user_actor

        - `email_address: string`

          format: email

        - `ip_address: string`

        - `user_agent: string`

        - `user_id: string`

      - `UnauthenticatedUserActor object`

        - `type: optional "unauthenticated_user_actor"`

          default: unauthenticated_user_actor

        - `ip_address: string`

        - `user_agent: string`

        - `unauthenticated_email_address: optional string or null`

          format: email

      - `AnthropicActor object`

        - `type: optional "anthropic_actor"`

          default: anthropic_actor

        - `email_address: optional string or null`

          format: email

      - `SystemActor object`

        Automated background processing performed by Anthropic systems, acting
        without a user or customer credential.

        - `type: optional "system_actor"`

          default: system_actor

        - `service: optional string or null`

          Name of the automated process that performed the action, when known.

      - `AgentActor object`

        An agent acting under its own identity rather than a user's.

        - `type: optional "agent_actor"`

          default: agent_actor

        - `agent_id: string`

          The agent's ID, such as "cagt_01HX...".

      - `AdminAPIKeyActor object`

        - `type: optional "admin_api_key_actor"`

          default: admin_api_key_actor

        - `admin_api_key_id: string`

        - `ip_address: string`

        - `user_agent: string`

      - `ServiceAccountActor object`

        - `type: optional "service_account_actor"`

          default: service_account_actor

        - `ip_address: string`

        - `service_account_id: string`

        - `user_agent: string`

      - `ScimDirectorySyncActor object`

        - `type: optional "scim_directory_sync_actor"`

          default: scim_directory_sync_actor

        - `directory_id: string`

        - `workos_event_id: string`

        - `idp_connection_type: optional string or null`

      - `FederatedIdentityActor object`

        A federated external workload authenticated via a verified OIDC token.

        Carries the verified issuer, subject, and audience claims from the
        presented JWT.

        - `type: optional "federated_identity_actor"`

          default: federated_identity_actor

        - `issuer: string`

        - `subject: string`

        - `audience: optional array of string`

        - `ip_address: optional string or null`

        - `user_agent: optional string or null`

      - `FederatedActor object`

        An external identity asserted by a trusted provider — a cloud-provider
        gateway or a customer-registered federation issuer — acting without an
        Anthropic-provisioned account or service account.

        - `type: optional "federated_actor"`

          default: federated_actor

        - `provider: Aws or Azure or Gcp or Oidc`

          - `Aws object`

            Asserting party: the AWS account the organization is bound to.

            - `type: optional "aws"`

              default: aws

            - `account_id: string`

            - `signed_principal: string`

              The AWS-signed ARN of the IAM principal that requested the token.

          - `Azure object`

            Asserting party: the Azure subscription the organization is bound to.

            - `type: optional "azure"`

              default: azure

            - `subscription_id: string`

          - `Gcp object`

            Asserting party: the GCP project the organization is bound to.

            - `type: optional "gcp"`

              default: gcp

            - `project_number: string`

          - `Oidc object`

            Asserting party: a customer-registered OIDC federation issuer.

            - `type: optional "oidc"`

              default: oidc

            - `issuer: optional string or null`

              The federation issuer's URL. Null when the presented credential failed verification.

        - `ip_address: optional string or null`

        - `subject: optional string or null`

          The provider's verified identifier for the caller; its form depends on the provider.

        - `user_agent: optional string or null`

      - `AttestedDeviceActor object`

        An attested mobile device authenticated via Apple App Attest.

        - `type: optional "attested_device_actor"`

          default: attested_device_actor

        - `external_client_id: string`

        - `kid_hash: string`

        - `ip_address: optional string or null`

        - `user_agent: optional string or null`

    - `previous_billing_type: string`

      The organization's billing type before this upgrade, for example "api_evaluation".

    - `id: optional string`

      Unique identifier for the activity e.g. 'activity_abcd1234'

    - `created_at: optional string`

      When this activity occurred.

      format: date-time

    - `organization_id: optional string or null`

      Organization ID this activity is associated with

    - `organization_uuid: optional string or null`

      Organization UUID where the activity occurred. Null when the activity is not tied to an organization (for example, login and logout events or calls to the Compliance API).

  - `PlatformClearanceWorkspaceGrantRequestCleared object`

    A workspace's clearance grant request was removed.

    - `type: optional "platform_clearance_workspace_grant_request_cleared"`

      default: platform_clearance_workspace_grant_request_cleared

    - `actor: APIActor or UserActor or UnauthenticatedUserActor or 9 more`

      - `APIActor object`

        - `type: optional "api_actor"`

          default: api_actor

        - `api_key_id: string`

        - `ip_address: string`

        - `user_agent: string`

      - `UserActor object`

        - `type: optional "user_actor"`

          default: user_actor

        - `email_address: string`

          format: email

        - `ip_address: string`

        - `user_agent: string`

        - `user_id: string`

      - `UnauthenticatedUserActor object`

        - `type: optional "unauthenticated_user_actor"`

          default: unauthenticated_user_actor

        - `ip_address: string`

        - `user_agent: string`

        - `unauthenticated_email_address: optional string or null`

          format: email

      - `AnthropicActor object`

        - `type: optional "anthropic_actor"`

          default: anthropic_actor

        - `email_address: optional string or null`

          format: email

      - `SystemActor object`

        Automated background processing performed by Anthropic systems, acting
        without a user or customer credential.

        - `type: optional "system_actor"`

          default: system_actor

        - `service: optional string or null`

          Name of the automated process that performed the action, when known.

      - `AgentActor object`

        An agent acting under its own identity rather than a user's.

        - `type: optional "agent_actor"`

          default: agent_actor

        - `agent_id: string`

          The agent's ID, such as "cagt_01HX...".

      - `AdminAPIKeyActor object`

        - `type: optional "admin_api_key_actor"`

          default: admin_api_key_actor

        - `admin_api_key_id: string`

        - `ip_address: string`

        - `user_agent: string`

      - `ServiceAccountActor object`

        - `type: optional "service_account_actor"`

          default: service_account_actor

        - `ip_address: string`

        - `service_account_id: string`

        - `user_agent: string`

      - `ScimDirectorySyncActor object`

        - `type: optional "scim_directory_sync_actor"`

          default: scim_directory_sync_actor

        - `directory_id: string`

        - `workos_event_id: string`

        - `idp_connection_type: optional string or null`

      - `FederatedIdentityActor object`

        A federated external workload authenticated via a verified OIDC token.

        Carries the verified issuer, subject, and audience claims from the
        presented JWT.

        - `type: optional "federated_identity_actor"`

          default: federated_identity_actor

        - `issuer: string`

        - `subject: string`

        - `audience: optional array of string`

        - `ip_address: optional string or null`

        - `user_agent: optional string or null`

      - `FederatedActor object`

        An external identity asserted by a trusted provider — a cloud-provider
        gateway or a customer-registered federation issuer — acting without an
        Anthropic-provisioned account or service account.

        - `type: optional "federated_actor"`

          default: federated_actor

        - `provider: Aws or Azure or Gcp or Oidc`

          - `Aws object`

            Asserting party: the AWS account the organization is bound to.

            - `type: optional "aws"`

              default: aws

            - `account_id: string`

            - `signed_principal: string`

              The AWS-signed ARN of the IAM principal that requested the token.

          - `Azure object`

            Asserting party: the Azure subscription the organization is bound to.

            - `type: optional "azure"`

              default: azure

            - `subscription_id: string`

          - `Gcp object`

            Asserting party: the GCP project the organization is bound to.

            - `type: optional "gcp"`

              default: gcp

            - `project_number: string`

          - `Oidc object`

            Asserting party: a customer-registered OIDC federation issuer.

            - `type: optional "oidc"`

              default: oidc

            - `issuer: optional string or null`

              The federation issuer's URL. Null when the presented credential failed verification.

        - `ip_address: optional string or null`

        - `subject: optional string or null`

          The provider's verified identifier for the caller; its form depends on the provider.

        - `user_agent: optional string or null`

      - `AttestedDeviceActor object`

        An attested mobile device authenticated via Apple App Attest.

        - `type: optional "attested_device_actor"`

          default: attested_device_actor

        - `external_client_id: string`

        - `kid_hash: string`

        - `ip_address: optional string or null`

        - `user_agent: optional string or null`

    - `grant_type: string`

      The clearance grant type

    - `workspace_id: string`

      Tagged ID of the workspace

    - `id: optional string`

      Unique identifier for the activity e.g. 'activity_abcd1234'

    - `created_at: optional string`

      When this activity occurred.

      format: date-time

    - `organization_id: optional string or null`

      Organization ID this activity is associated with

    - `organization_uuid: optional string or null`

      Organization UUID where the activity occurred. Null when the activity is not tied to an organization (for example, login and logout events or calls to the Compliance API).

  - `PlatformClearanceWorkspaceGrantRequestSet object`

    A workspace's clearance grant request was created or updated.

    - `type: optional "platform_clearance_workspace_grant_request_set"`

      default: platform_clearance_workspace_grant_request_set

    - `actor: APIActor or UserActor or UnauthenticatedUserActor or 9 more`

      - `APIActor object`

        - `type: optional "api_actor"`

          default: api_actor

        - `api_key_id: string`

        - `ip_address: string`

        - `user_agent: string`

      - `UserActor object`

        - `type: optional "user_actor"`

          default: user_actor

        - `email_address: string`

          format: email

        - `ip_address: string`

        - `user_agent: string`

        - `user_id: string`

      - `UnauthenticatedUserActor object`

        - `type: optional "unauthenticated_user_actor"`

          default: unauthenticated_user_actor

        - `ip_address: string`

        - `user_agent: string`

        - `unauthenticated_email_address: optional string or null`

          format: email

      - `AnthropicActor object`

        - `type: optional "anthropic_actor"`

          default: anthropic_actor

        - `email_address: optional string or null`

          format: email

      - `SystemActor object`

        Automated background processing performed by Anthropic systems, acting
        without a user or customer credential.

        - `type: optional "system_actor"`

          default: system_actor

        - `service: optional string or null`

          Name of the automated process that performed the action, when known.

      - `AgentActor object`

        An agent acting under its own identity rather than a user's.

        - `type: optional "agent_actor"`

          default: agent_actor

        - `agent_id: string`

          The agent's ID, such as "cagt_01HX...".

      - `AdminAPIKeyActor object`

        - `type: optional "admin_api_key_actor"`

          default: admin_api_key_actor

        - `admin_api_key_id: string`

        - `ip_address: string`

        - `user_agent: string`

      - `ServiceAccountActor object`

        - `type: optional "service_account_actor"`

          default: service_account_actor

        - `ip_address: string`

        - `service_account_id: string`

        - `user_agent: string`

      - `ScimDirectorySyncActor object`

        - `type: optional "scim_directory_sync_actor"`

          default: scim_directory_sync_actor

        - `directory_id: string`

        - `workos_event_id: string`

        - `idp_connection_type: optional string or null`

      - `FederatedIdentityActor object`

        A federated external workload authenticated via a verified OIDC token.

        Carries the verified issuer, subject, and audience claims from the
        presented JWT.

        - `type: optional "federated_identity_actor"`

          default: federated_identity_actor

        - `issuer: string`

        - `subject: string`

        - `audience: optional array of string`

        - `ip_address: optional string or null`

        - `user_agent: optional string or null`

      - `FederatedActor object`

        An external identity asserted by a trusted provider — a cloud-provider
        gateway or a customer-registered federation issuer — acting without an
        Anthropic-provisioned account or service account.

        - `type: optional "federated_actor"`

          default: federated_actor

        - `provider: Aws or Azure or Gcp or Oidc`

          - `Aws object`

            Asserting party: the AWS account the organization is bound to.

            - `type: optional "aws"`

              default: aws

            - `account_id: string`

            - `signed_principal: string`

              The AWS-signed ARN of the IAM principal that requested the token.

          - `Azure object`

            Asserting party: the Azure subscription the organization is bound to.

            - `type: optional "azure"`

              default: azure

            - `subscription_id: string`

          - `Gcp object`

            Asserting party: the GCP project the organization is bound to.

            - `type: optional "gcp"`

              default: gcp

            - `project_number: string`

          - `Oidc object`

            Asserting party: a customer-registered OIDC federation issuer.

            - `type: optional "oidc"`

              default: oidc

            - `issuer: optional string or null`

              The federation issuer's URL. Null when the presented credential failed verification.

        - `ip_address: optional string or null`

        - `subject: optional string or null`

          The provider's verified identifier for the caller; its form depends on the provider.

        - `user_agent: optional string or null`

      - `AttestedDeviceActor object`

        An attested mobile device authenticated via Apple App Attest.

        - `type: optional "attested_device_actor"`

          default: attested_device_actor

        - `external_client_id: string`

        - `kid_hash: string`

        - `ip_address: optional string or null`

        - `user_agent: optional string or null`

    - `grant_type: string`

      The clearance grant type

    - `opt_decision: "opt_in" or "opt_out" or "unspecified"`

      Whether the workspace is opted in or out of the grant

      - `"opt_in"`

      - `"opt_out"`

      - `"unspecified"`

    - `workspace_id: string`

      Tagged ID of the workspace

    - `id: optional string`

      Unique identifier for the activity e.g. 'activity_abcd1234'

    - `created_at: optional string`

      When this activity occurred.

      format: date-time

    - `organization_id: optional string or null`

      Organization ID this activity is associated with

    - `organization_uuid: optional string or null`

      Organization UUID where the activity occurred. Null when the activity is not tied to an organization (for example, login and logout events or calls to the Compliance API).

  - `PlatformClearanceWorkspaceProgramRequestCleared object`

    A workspace's clearance program assignment was removed.

    - `type: optional "platform_clearance_workspace_program_request_cleared"`

      default: platform_clearance_workspace_program_request_cleared

    - `actor: APIActor or UserActor or UnauthenticatedUserActor or 9 more`

      - `APIActor object`

        - `type: optional "api_actor"`

          default: api_actor

        - `api_key_id: string`

        - `ip_address: string`

        - `user_agent: string`

      - `UserActor object`

        - `type: optional "user_actor"`

          default: user_actor

        - `email_address: string`

          format: email

        - `ip_address: string`

        - `user_agent: string`

        - `user_id: string`

      - `UnauthenticatedUserActor object`

        - `type: optional "unauthenticated_user_actor"`

          default: unauthenticated_user_actor

        - `ip_address: string`

        - `user_agent: string`

        - `unauthenticated_email_address: optional string or null`

          format: email

      - `AnthropicActor object`

        - `type: optional "anthropic_actor"`

          default: anthropic_actor

        - `email_address: optional string or null`

          format: email

      - `SystemActor object`

        Automated background processing performed by Anthropic systems, acting
        without a user or customer credential.

        - `type: optional "system_actor"`

          default: system_actor

        - `service: optional string or null`

          Name of the automated process that performed the action, when known.

      - `AgentActor object`

        An agent acting under its own identity rather than a user's.

        - `type: optional "agent_actor"`

          default: agent_actor

        - `agent_id: string`

          The agent's ID, such as "cagt_01HX...".

      - `AdminAPIKeyActor object`

        - `type: optional "admin_api_key_actor"`

          default: admin_api_key_actor

        - `admin_api_key_id: string`

        - `ip_address: string`

        - `user_agent: string`

      - `ServiceAccountActor object`

        - `type: optional "service_account_actor"`

          default: service_account_actor

        - `ip_address: string`

        - `service_account_id: string`

        - `user_agent: string`

      - `ScimDirectorySyncActor object`

        - `type: optional "scim_directory_sync_actor"`

          default: scim_directory_sync_actor

        - `directory_id: string`

        - `workos_event_id: string`

        - `idp_connection_type: optional string or null`

      - `FederatedIdentityActor object`

        A federated external workload authenticated via a verified OIDC token.

        Carries the verified issuer, subject, and audience claims from the
        presented JWT.

        - `type: optional "federated_identity_actor"`

          default: federated_identity_actor

        - `issuer: string`

        - `subject: string`

        - `audience: optional array of string`

        - `ip_address: optional string or null`

        - `user_agent: optional string or null`

      - `FederatedActor object`

        An external identity asserted by a trusted provider — a cloud-provider
        gateway or a customer-registered federation issuer — acting without an
        Anthropic-provisioned account or service account.

        - `type: optional "federated_actor"`

          default: federated_actor

        - `provider: Aws or Azure or Gcp or Oidc`

          - `Aws object`

            Asserting party: the AWS account the organization is bound to.

            - `type: optional "aws"`

              default: aws

            - `account_id: string`

            - `signed_principal: string`

              The AWS-signed ARN of the IAM principal that requested the token.

          - `Azure object`

            Asserting party: the Azure subscription the organization is bound to.

            - `type: optional "azure"`

              default: azure

            - `subscription_id: string`

          - `Gcp object`

            Asserting party: the GCP project the organization is bound to.

            - `type: optional "gcp"`

              default: gcp

            - `project_number: string`

          - `Oidc object`

            Asserting party: a customer-registered OIDC federation issuer.

            - `type: optional "oidc"`

              default: oidc

            - `issuer: optional string or null`

              The federation issuer's URL. Null when the presented credential failed verification.

        - `ip_address: optional string or null`

        - `subject: optional string or null`

          The provider's verified identifier for the caller; its form depends on the provider.

        - `user_agent: optional string or null`

      - `AttestedDeviceActor object`

        An attested mobile device authenticated via Apple App Attest.

        - `type: optional "attested_device_actor"`

          default: attested_device_actor

        - `external_client_id: string`

        - `kid_hash: string`

        - `ip_address: optional string or null`

        - `user_agent: optional string or null`

    - `program_slug: string`

      The clearance program's identifier

    - `workspace_id: string`

      Tagged ID of the workspace

    - `id: optional string`

      Unique identifier for the activity e.g. 'activity_abcd1234'

    - `created_at: optional string`

      When this activity occurred.

      format: date-time

    - `organization_id: optional string or null`

      Organization ID this activity is associated with

    - `organization_uuid: optional string or null`

      Organization UUID where the activity occurred. Null when the activity is not tied to an organization (for example, login and logout events or calls to the Compliance API).

  - `PlatformClearanceWorkspaceProgramRequestSet object`

    A workspace's clearance program assignment was created or updated.

    - `type: optional "platform_clearance_workspace_program_request_set"`

      default: platform_clearance_workspace_program_request_set

    - `actor: APIActor or UserActor or UnauthenticatedUserActor or 9 more`

      - `APIActor object`

        - `type: optional "api_actor"`

          default: api_actor

        - `api_key_id: string`

        - `ip_address: string`

        - `user_agent: string`

      - `UserActor object`

        - `type: optional "user_actor"`

          default: user_actor

        - `email_address: string`

          format: email

        - `ip_address: string`

        - `user_agent: string`

        - `user_id: string`

      - `UnauthenticatedUserActor object`

        - `type: optional "unauthenticated_user_actor"`

          default: unauthenticated_user_actor

        - `ip_address: string`

        - `user_agent: string`

        - `unauthenticated_email_address: optional string or null`

          format: email

      - `AnthropicActor object`

        - `type: optional "anthropic_actor"`

          default: anthropic_actor

        - `email_address: optional string or null`

          format: email

      - `SystemActor object`

        Automated background processing performed by Anthropic systems, acting
        without a user or customer credential.

        - `type: optional "system_actor"`

          default: system_actor

        - `service: optional string or null`

          Name of the automated process that performed the action, when known.

      - `AgentActor object`

        An agent acting under its own identity rather than a user's.

        - `type: optional "agent_actor"`

          default: agent_actor

        - `agent_id: string`

          The agent's ID, such as "cagt_01HX...".

      - `AdminAPIKeyActor object`

        - `type: optional "admin_api_key_actor"`

          default: admin_api_key_actor

        - `admin_api_key_id: string`

        - `ip_address: string`

        - `user_agent: string`

      - `ServiceAccountActor object`

        - `type: optional "service_account_actor"`

          default: service_account_actor

        - `ip_address: string`

        - `service_account_id: string`

        - `user_agent: string`

      - `ScimDirectorySyncActor object`

        - `type: optional "scim_directory_sync_actor"`

          default: scim_directory_sync_actor

        - `directory_id: string`

        - `workos_event_id: string`

        - `idp_connection_type: optional string or null`

      - `FederatedIdentityActor object`

        A federated external workload authenticated via a verified OIDC token.

        Carries the verified issuer, subject, and audience claims from the
        presented JWT.

        - `type: optional "federated_identity_actor"`

          default: federated_identity_actor

        - `issuer: string`

        - `subject: string`

        - `audience: optional array of string`

        - `ip_address: optional string or null`

        - `user_agent: optional string or null`

      - `FederatedActor object`

        An external identity asserted by a trusted provider — a cloud-provider
        gateway or a customer-registered federation issuer — acting without an
        Anthropic-provisioned account or service account.

        - `type: optional "federated_actor"`

          default: federated_actor

        - `provider: Aws or Azure or Gcp or Oidc`

          - `Aws object`

            Asserting party: the AWS account the organization is bound to.

            - `type: optional "aws"`

              default: aws

            - `account_id: string`

            - `signed_principal: string`

              The AWS-signed ARN of the IAM principal that requested the token.

          - `Azure object`

            Asserting party: the Azure subscription the organization is bound to.

            - `type: optional "azure"`

              default: azure

            - `subscription_id: string`

          - `Gcp object`

            Asserting party: the GCP project the organization is bound to.

            - `type: optional "gcp"`

              default: gcp

            - `project_number: string`

          - `Oidc object`

            Asserting party: a customer-registered OIDC federation issuer.

            - `type: optional "oidc"`

              default: oidc

            - `issuer: optional string or null`

              The federation issuer's URL. Null when the presented credential failed verification.

        - `ip_address: optional string or null`

        - `subject: optional string or null`

          The provider's verified identifier for the caller; its form depends on the provider.

        - `user_agent: optional string or null`

      - `AttestedDeviceActor object`

        An attested mobile device authenticated via Apple App Attest.

        - `type: optional "attested_device_actor"`

          default: attested_device_actor

        - `external_client_id: string`

        - `kid_hash: string`

        - `ip_address: optional string or null`

        - `user_agent: optional string or null`

    - `opt_decision: "opt_in" or "opt_out" or "unspecified"`

      Whether the workspace is opted in or out of the program

      - `"opt_in"`

      - `"opt_out"`

      - `"unspecified"`

    - `program_slug: string`

      The clearance program's identifier

    - `workspace_id: string`

      Tagged ID of the workspace

    - `id: optional string`

      Unique identifier for the activity e.g. 'activity_abcd1234'

    - `created_at: optional string`

      When this activity occurred.

      format: date-time

    - `organization_id: optional string or null`

      Organization ID this activity is associated with

    - `organization_uuid: optional string or null`

      Organization UUID where the activity occurred. Null when the activity is not tied to an organization (for example, login and logout events or calls to the Compliance API).

  - `PlatformCostReportViewed object`

    The cost report was viewed.

    - `type: optional "platform_cost_report_viewed"`

      default: platform_cost_report_viewed

    - `actor: APIActor or UserActor or UnauthenticatedUserActor or 9 more`

      - `APIActor object`

        - `type: optional "api_actor"`

          default: api_actor

        - `api_key_id: string`

        - `ip_address: string`

        - `user_agent: string`

      - `UserActor object`

        - `type: optional "user_actor"`

          default: user_actor

        - `email_address: string`

          format: email

        - `ip_address: string`

        - `user_agent: string`

        - `user_id: string`

      - `UnauthenticatedUserActor object`

        - `type: optional "unauthenticated_user_actor"`

          default: unauthenticated_user_actor

        - `ip_address: string`

        - `user_agent: string`

        - `unauthenticated_email_address: optional string or null`

          format: email

      - `AnthropicActor object`

        - `type: optional "anthropic_actor"`

          default: anthropic_actor

        - `email_address: optional string or null`

          format: email

      - `SystemActor object`

        Automated background processing performed by Anthropic systems, acting
        without a user or customer credential.

        - `type: optional "system_actor"`

          default: system_actor

        - `service: optional string or null`

          Name of the automated process that performed the action, when known.

      - `AgentActor object`

        An agent acting under its own identity rather than a user's.

        - `type: optional "agent_actor"`

          default: agent_actor

        - `agent_id: string`

          The agent's ID, such as "cagt_01HX...".

      - `AdminAPIKeyActor object`

        - `type: optional "admin_api_key_actor"`

          default: admin_api_key_actor

        - `admin_api_key_id: string`

        - `ip_address: string`

        - `user_agent: string`

      - `ServiceAccountActor object`

        - `type: optional "service_account_actor"`

          default: service_account_actor

        - `ip_address: string`

        - `service_account_id: string`

        - `user_agent: string`

      - `ScimDirectorySyncActor object`

        - `type: optional "scim_directory_sync_actor"`

          default: scim_directory_sync_actor

        - `directory_id: string`

        - `workos_event_id: string`

        - `idp_connection_type: optional string or null`

      - `FederatedIdentityActor object`

        A federated external workload authenticated via a verified OIDC token.

        Carries the verified issuer, subject, and audience claims from the
        presented JWT.

        - `type: optional "federated_identity_actor"`

          default: federated_identity_actor

        - `issuer: string`

        - `subject: string`

        - `audience: optional array of string`

        - `ip_address: optional string or null`

        - `user_agent: optional string or null`

      - `FederatedActor object`

        An external identity asserted by a trusted provider — a cloud-provider
        gateway or a customer-registered federation issuer — acting without an
        Anthropic-provisioned account or service account.

        - `type: optional "federated_actor"`

          default: federated_actor

        - `provider: Aws or Azure or Gcp or Oidc`

          - `Aws object`

            Asserting party: the AWS account the organization is bound to.

            - `type: optional "aws"`

              default: aws

            - `account_id: string`

            - `signed_principal: string`

              The AWS-signed ARN of the IAM principal that requested the token.

          - `Azure object`

            Asserting party: the Azure subscription the organization is bound to.

            - `type: optional "azure"`

              default: azure

            - `subscription_id: string`

          - `Gcp object`

            Asserting party: the GCP project the organization is bound to.

            - `type: optional "gcp"`

              default: gcp

            - `project_number: string`

          - `Oidc object`

            Asserting party: a customer-registered OIDC federation issuer.

            - `type: optional "oidc"`

              default: oidc

            - `issuer: optional string or null`

              The federation issuer's URL. Null when the presented credential failed verification.

        - `ip_address: optional string or null`

        - `subject: optional string or null`

          The provider's verified identifier for the caller; its form depends on the provider.

        - `user_agent: optional string or null`

      - `AttestedDeviceActor object`

        An attested mobile device authenticated via Apple App Attest.

        - `type: optional "attested_device_actor"`

          default: attested_device_actor

        - `external_client_id: string`

        - `kid_hash: string`

        - `ip_address: optional string or null`

        - `user_agent: optional string or null`

    - `id: optional string`

      Unique identifier for the activity e.g. 'activity_abcd1234'

    - `created_at: optional string`

      When this activity occurred.

      format: date-time

    - `organization_id: optional string or null`

      Organization ID this activity is associated with

    - `organization_uuid: optional string or null`

      Organization UUID where the activity occurred. Null when the activity is not tied to an organization (for example, login and logout events or calls to the Compliance API).

  - `PlatformDreamArchived object`

    A Dream (asynchronous memory-consolidation job) was archived.

    - `type: optional "platform_dream_archived"`

      default: platform_dream_archived

    - `actor: APIActor or UserActor or UnauthenticatedUserActor or 9 more`

      - `APIActor object`

        - `type: optional "api_actor"`

          default: api_actor

        - `api_key_id: string`

        - `ip_address: string`

        - `user_agent: string`

      - `UserActor object`

        - `type: optional "user_actor"`

          default: user_actor

        - `email_address: string`

          format: email

        - `ip_address: string`

        - `user_agent: string`

        - `user_id: string`

      - `UnauthenticatedUserActor object`

        - `type: optional "unauthenticated_user_actor"`

          default: unauthenticated_user_actor

        - `ip_address: string`

        - `user_agent: string`

        - `unauthenticated_email_address: optional string or null`

          format: email

      - `AnthropicActor object`

        - `type: optional "anthropic_actor"`

          default: anthropic_actor

        - `email_address: optional string or null`

          format: email

      - `SystemActor object`

        Automated background processing performed by Anthropic systems, acting
        without a user or customer credential.

        - `type: optional "system_actor"`

          default: system_actor

        - `service: optional string or null`

          Name of the automated process that performed the action, when known.

      - `AgentActor object`

        An agent acting under its own identity rather than a user's.

        - `type: optional "agent_actor"`

          default: agent_actor

        - `agent_id: string`

          The agent's ID, such as "cagt_01HX...".

      - `AdminAPIKeyActor object`

        - `type: optional "admin_api_key_actor"`

          default: admin_api_key_actor

        - `admin_api_key_id: string`

        - `ip_address: string`

        - `user_agent: string`

      - `ServiceAccountActor object`

        - `type: optional "service_account_actor"`

          default: service_account_actor

        - `ip_address: string`

        - `service_account_id: string`

        - `user_agent: string`

      - `ScimDirectorySyncActor object`

        - `type: optional "scim_directory_sync_actor"`

          default: scim_directory_sync_actor

        - `directory_id: string`

        - `workos_event_id: string`

        - `idp_connection_type: optional string or null`

      - `FederatedIdentityActor object`

        A federated external workload authenticated via a verified OIDC token.

        Carries the verified issuer, subject, and audience claims from the
        presented JWT.

        - `type: optional "federated_identity_actor"`

          default: federated_identity_actor

        - `issuer: string`

        - `subject: string`

        - `audience: optional array of string`

        - `ip_address: optional string or null`

        - `user_agent: optional string or null`

      - `FederatedActor object`

        An external identity asserted by a trusted provider — a cloud-provider
        gateway or a customer-registered federation issuer — acting without an
        Anthropic-provisioned account or service account.

        - `type: optional "federated_actor"`

          default: federated_actor

        - `provider: Aws or Azure or Gcp or Oidc`

          - `Aws object`

            Asserting party: the AWS account the organization is bound to.

            - `type: optional "aws"`

              default: aws

            - `account_id: string`

            - `signed_principal: string`

              The AWS-signed ARN of the IAM principal that requested the token.

          - `Azure object`

            Asserting party: the Azure subscription the organization is bound to.

            - `type: optional "azure"`

              default: azure

            - `subscription_id: string`

          - `Gcp object`

            Asserting party: the GCP project the organization is bound to.

            - `type: optional "gcp"`

              default: gcp

            - `project_number: string`

          - `Oidc object`

            Asserting party: a customer-registered OIDC federation issuer.

            - `type: optional "oidc"`

              default: oidc

            - `issuer: optional string or null`

              The federation issuer's URL. Null when the presented credential failed verification.

        - `ip_address: optional string or null`

        - `subject: optional string or null`

          The provider's verified identifier for the caller; its form depends on the provider.

        - `user_agent: optional string or null`

      - `AttestedDeviceActor object`

        An attested mobile device authenticated via Apple App Attest.

        - `type: optional "attested_device_actor"`

          default: attested_device_actor

        - `external_client_id: string`

        - `kid_hash: string`

        - `ip_address: optional string or null`

        - `user_agent: optional string or null`

    - `dream_id: string`

      Tagged dream ID, e.g. "drm_01HX...".

    - `id: optional string`

      Unique identifier for the activity e.g. 'activity_abcd1234'

    - `created_at: optional string`

      When this activity occurred.

      format: date-time

    - `organization_id: optional string or null`

      Organization ID this activity is associated with

    - `organization_uuid: optional string or null`

      Organization UUID where the activity occurred. Null when the activity is not tied to an organization (for example, login and logout events or calls to the Compliance API).

    - `workspace_id: optional string or null`

      Tagged ID of the workspace the dream belongs to, e.g. "wrkspc_01HX...". For organization-scoped credentials this is the organization's default workspace.

  - `PlatformDreamCancelled object`

    A Dream (asynchronous memory-consolidation job) was cancelled before it completed.

    - `type: optional "platform_dream_cancelled"`

      default: platform_dream_cancelled

    - `actor: APIActor or UserActor or UnauthenticatedUserActor or 9 more`

      - `APIActor object`

        - `type: optional "api_actor"`

          default: api_actor

        - `api_key_id: string`

        - `ip_address: string`

        - `user_agent: string`

      - `UserActor object`

        - `type: optional "user_actor"`

          default: user_actor

        - `email_address: string`

          format: email

        - `ip_address: string`

        - `user_agent: string`

        - `user_id: string`

      - `UnauthenticatedUserActor object`

        - `type: optional "unauthenticated_user_actor"`

          default: unauthenticated_user_actor

        - `ip_address: string`

        - `user_agent: string`

        - `unauthenticated_email_address: optional string or null`

          format: email

      - `AnthropicActor object`

        - `type: optional "anthropic_actor"`

          default: anthropic_actor

        - `email_address: optional string or null`

          format: email

      - `SystemActor object`

        Automated background processing performed by Anthropic systems, acting
        without a user or customer credential.

        - `type: optional "system_actor"`

          default: system_actor

        - `service: optional string or null`

          Name of the automated process that performed the action, when known.

      - `AgentActor object`

        An agent acting under its own identity rather than a user's.

        - `type: optional "agent_actor"`

          default: agent_actor

        - `agent_id: string`

          The agent's ID, such as "cagt_01HX...".

      - `AdminAPIKeyActor object`

        - `type: optional "admin_api_key_actor"`

          default: admin_api_key_actor

        - `admin_api_key_id: string`

        - `ip_address: string`

        - `user_agent: string`

      - `ServiceAccountActor object`

        - `type: optional "service_account_actor"`

          default: service_account_actor

        - `ip_address: string`

        - `service_account_id: string`

        - `user_agent: string`

      - `ScimDirectorySyncActor object`

        - `type: optional "scim_directory_sync_actor"`

          default: scim_directory_sync_actor

        - `directory_id: string`

        - `workos_event_id: string`

        - `idp_connection_type: optional string or null`

      - `FederatedIdentityActor object`

        A federated external workload authenticated via a verified OIDC token.

        Carries the verified issuer, subject, and audience claims from the
        presented JWT.

        - `type: optional "federated_identity_actor"`

          default: federated_identity_actor

        - `issuer: string`

        - `subject: string`

        - `audience: optional array of string`

        - `ip_address: optional string or null`

        - `user_agent: optional string or null`

      - `FederatedActor object`

        An external identity asserted by a trusted provider — a cloud-provider
        gateway or a customer-registered federation issuer — acting without an
        Anthropic-provisioned account or service account.

        - `type: optional "federated_actor"`

          default: federated_actor

        - `provider: Aws or Azure or Gcp or Oidc`

          - `Aws object`

            Asserting party: the AWS account the organization is bound to.

            - `type: optional "aws"`

              default: aws

            - `account_id: string`

            - `signed_principal: string`

              The AWS-signed ARN of the IAM principal that requested the token.

          - `Azure object`

            Asserting party: the Azure subscription the organization is bound to.

            - `type: optional "azure"`

              default: azure

            - `subscription_id: string`

          - `Gcp object`

            Asserting party: the GCP project the organization is bound to.

            - `type: optional "gcp"`

              default: gcp

            - `project_number: string`

          - `Oidc object`

            Asserting party: a customer-registered OIDC federation issuer.

            - `type: optional "oidc"`

              default: oidc

            - `issuer: optional string or null`

              The federation issuer's URL. Null when the presented credential failed verification.

        - `ip_address: optional string or null`

        - `subject: optional string or null`

          The provider's verified identifier for the caller; its form depends on the provider.

        - `user_agent: optional string or null`

      - `AttestedDeviceActor object`

        An attested mobile device authenticated via Apple App Attest.

        - `type: optional "attested_device_actor"`

          default: attested_device_actor

        - `external_client_id: string`

        - `kid_hash: string`

        - `ip_address: optional string or null`

        - `user_agent: optional string or null`

    - `dream_id: string`

      Tagged dream ID, e.g. "drm_01HX...".

    - `id: optional string`

      Unique identifier for the activity e.g. 'activity_abcd1234'

    - `created_at: optional string`

      When this activity occurred.

      format: date-time

    - `organization_id: optional string or null`

      Organization ID this activity is associated with

    - `organization_uuid: optional string or null`

      Organization UUID where the activity occurred. Null when the activity is not tied to an organization (for example, login and logout events or calls to the Compliance API).

    - `workspace_id: optional string or null`

      Tagged ID of the workspace the dream belongs to, e.g. "wrkspc_01HX...". For organization-scoped credentials this is the organization's default workspace.

  - `PlatformDreamCreated object`

    A Dream (asynchronous memory-consolidation job) was created.

    - `type: optional "platform_dream_created"`

      default: platform_dream_created

    - `actor: APIActor or UserActor or UnauthenticatedUserActor or 9 more`

      - `APIActor object`

        - `type: optional "api_actor"`

          default: api_actor

        - `api_key_id: string`

        - `ip_address: string`

        - `user_agent: string`

      - `UserActor object`

        - `type: optional "user_actor"`

          default: user_actor

        - `email_address: string`

          format: email

        - `ip_address: string`

        - `user_agent: string`

        - `user_id: string`

      - `UnauthenticatedUserActor object`

        - `type: optional "unauthenticated_user_actor"`

          default: unauthenticated_user_actor

        - `ip_address: string`

        - `user_agent: string`

        - `unauthenticated_email_address: optional string or null`

          format: email

      - `AnthropicActor object`

        - `type: optional "anthropic_actor"`

          default: anthropic_actor

        - `email_address: optional string or null`

          format: email

      - `SystemActor object`

        Automated background processing performed by Anthropic systems, acting
        without a user or customer credential.

        - `type: optional "system_actor"`

          default: system_actor

        - `service: optional string or null`

          Name of the automated process that performed the action, when known.

      - `AgentActor object`

        An agent acting under its own identity rather than a user's.

        - `type: optional "agent_actor"`

          default: agent_actor

        - `agent_id: string`

          The agent's ID, such as "cagt_01HX...".

      - `AdminAPIKeyActor object`

        - `type: optional "admin_api_key_actor"`

          default: admin_api_key_actor

        - `admin_api_key_id: string`

        - `ip_address: string`

        - `user_agent: string`

      - `ServiceAccountActor object`

        - `type: optional "service_account_actor"`

          default: service_account_actor

        - `ip_address: string`

        - `service_account_id: string`

        - `user_agent: string`

      - `ScimDirectorySyncActor object`

        - `type: optional "scim_directory_sync_actor"`

          default: scim_directory_sync_actor

        - `directory_id: string`

        - `workos_event_id: string`

        - `idp_connection_type: optional string or null`

      - `FederatedIdentityActor object`

        A federated external workload authenticated via a verified OIDC token.

        Carries the verified issuer, subject, and audience claims from the
        presented JWT.

        - `type: optional "federated_identity_actor"`

          default: federated_identity_actor

        - `issuer: string`

        - `subject: string`

        - `audience: optional array of string`

        - `ip_address: optional string or null`

        - `user_agent: optional string or null`

      - `FederatedActor object`

        An external identity asserted by a trusted provider — a cloud-provider
        gateway or a customer-registered federation issuer — acting without an
        Anthropic-provisioned account or service account.

        - `type: optional "federated_actor"`

          default: federated_actor

        - `provider: Aws or Azure or Gcp or Oidc`

          - `Aws object`

            Asserting party: the AWS account the organization is bound to.

            - `type: optional "aws"`

              default: aws

            - `account_id: string`

            - `signed_principal: string`

              The AWS-signed ARN of the IAM principal that requested the token.

          - `Azure object`

            Asserting party: the Azure subscription the organization is bound to.

            - `type: optional "azure"`

              default: azure

            - `subscription_id: string`

          - `Gcp object`

            Asserting party: the GCP project the organization is bound to.

            - `type: optional "gcp"`

              default: gcp

            - `project_number: string`

          - `Oidc object`

            Asserting party: a customer-registered OIDC federation issuer.

            - `type: optional "oidc"`

              default: oidc

            - `issuer: optional string or null`

              The federation issuer's URL. Null when the presented credential failed verification.

        - `ip_address: optional string or null`

        - `subject: optional string or null`

          The provider's verified identifier for the caller; its form depends on the provider.

        - `user_agent: optional string or null`

      - `AttestedDeviceActor object`

        An attested mobile device authenticated via Apple App Attest.

        - `type: optional "attested_device_actor"`

          default: attested_device_actor

        - `external_client_id: string`

        - `kid_hash: string`

        - `ip_address: optional string or null`

        - `user_agent: optional string or null`

    - `dream_id: string`

      Tagged dream ID, e.g. "drm_01HX...".

    - `id: optional string`

      Unique identifier for the activity e.g. 'activity_abcd1234'

    - `created_at: optional string`

      When this activity occurred.

      format: date-time

    - `organization_id: optional string or null`

      Organization ID this activity is associated with

    - `organization_uuid: optional string or null`

      Organization UUID where the activity occurred. Null when the activity is not tied to an organization (for example, login and logout events or calls to the Compliance API).

    - `workspace_id: optional string or null`

      Tagged ID of the workspace the dream belongs to, e.g. "wrkspc_01HX...". For organization-scoped credentials this is the organization's default workspace.

  - `PlatformFederatedAuthentication object`

    A federated workload identity attempted to exchange an OIDC token for Anthropic API credentials, or an OAuth app attempted to authenticate with a token from its identity provider.

    - `type: optional "platform_federated_authentication"`

      default: platform_federated_authentication

    - `actor: APIActor or UserActor or UnauthenticatedUserActor or 9 more`

      - `APIActor object`

        - `type: optional "api_actor"`

          default: api_actor

        - `api_key_id: string`

        - `ip_address: string`

        - `user_agent: string`

      - `UserActor object`

        - `type: optional "user_actor"`

          default: user_actor

        - `email_address: string`

          format: email

        - `ip_address: string`

        - `user_agent: string`

        - `user_id: string`

      - `UnauthenticatedUserActor object`

        - `type: optional "unauthenticated_user_actor"`

          default: unauthenticated_user_actor

        - `ip_address: string`

        - `user_agent: string`

        - `unauthenticated_email_address: optional string or null`

          format: email

      - `AnthropicActor object`

        - `type: optional "anthropic_actor"`

          default: anthropic_actor

        - `email_address: optional string or null`

          format: email

      - `SystemActor object`

        Automated background processing performed by Anthropic systems, acting
        without a user or customer credential.

        - `type: optional "system_actor"`

          default: system_actor

        - `service: optional string or null`

          Name of the automated process that performed the action, when known.

      - `AgentActor object`

        An agent acting under its own identity rather than a user's.

        - `type: optional "agent_actor"`

          default: agent_actor

        - `agent_id: string`

          The agent's ID, such as "cagt_01HX...".

      - `AdminAPIKeyActor object`

        - `type: optional "admin_api_key_actor"`

          default: admin_api_key_actor

        - `admin_api_key_id: string`

        - `ip_address: string`

        - `user_agent: string`

      - `ServiceAccountActor object`

        - `type: optional "service_account_actor"`

          default: service_account_actor

        - `ip_address: string`

        - `service_account_id: string`

        - `user_agent: string`

      - `ScimDirectorySyncActor object`

        - `type: optional "scim_directory_sync_actor"`

          default: scim_directory_sync_actor

        - `directory_id: string`

        - `workos_event_id: string`

        - `idp_connection_type: optional string or null`

      - `FederatedIdentityActor object`

        A federated external workload authenticated via a verified OIDC token.

        Carries the verified issuer, subject, and audience claims from the
        presented JWT.

        - `type: optional "federated_identity_actor"`

          default: federated_identity_actor

        - `issuer: string`

        - `subject: string`

        - `audience: optional array of string`

        - `ip_address: optional string or null`

        - `user_agent: optional string or null`

      - `FederatedActor object`

        An external identity asserted by a trusted provider — a cloud-provider
        gateway or a customer-registered federation issuer — acting without an
        Anthropic-provisioned account or service account.

        - `type: optional "federated_actor"`

          default: federated_actor

        - `provider: Aws or Azure or Gcp or Oidc`

          - `Aws object`

            Asserting party: the AWS account the organization is bound to.

            - `type: optional "aws"`

              default: aws

            - `account_id: string`

            - `signed_principal: string`

              The AWS-signed ARN of the IAM principal that requested the token.

          - `Azure object`

            Asserting party: the Azure subscription the organization is bound to.

            - `type: optional "azure"`

              default: azure

            - `subscription_id: string`

          - `Gcp object`

            Asserting party: the GCP project the organization is bound to.

            - `type: optional "gcp"`

              default: gcp

            - `project_number: string`

          - `Oidc object`

            Asserting party: a customer-registered OIDC federation issuer.

            - `type: optional "oidc"`

              default: oidc

            - `issuer: optional string or null`

              The federation issuer's URL. Null when the presented credential failed verification.

        - `ip_address: optional string or null`

        - `subject: optional string or null`

          The provider's verified identifier for the caller; its form depends on the provider.

        - `user_agent: optional string or null`

      - `AttestedDeviceActor object`

        An attested mobile device authenticated via Apple App Attest.

        - `type: optional "attested_device_actor"`

          default: attested_device_actor

        - `external_client_id: string`

        - `kid_hash: string`

        - `ip_address: optional string or null`

        - `user_agent: optional string or null`

    - `id: optional string`

      Unique identifier for the activity e.g. 'activity_abcd1234'

    - `created_at: optional string`

      When this activity occurred.

      format: date-time

    - `event_data: optional object or null`

      Details of the authentication attempt.

      - `federation_rule_id: optional string or null`

        The federation rule that matched the request, e.g. "fdrl_01HXZ4J2N8K5P7R9T3V6W1Y4M0".

      - `issuer_id: optional string or null`

        The registered identity issuer for the request, e.g. "fdis_01HXZ4H5M3K8P1R7T9V2W6Y4N0".

      - `oauth_app_id: optional string or null`

        The OAuth app the caller requested to authenticate as, e.g. "clid_01HXZ4...". Absent when the caller was not authenticating as an OAuth app.

      - `oidc_token: optional object or null`

        Details of the presented OIDC token.

        - `claims: optional map[unknown] or null`

          The verified claims from the presented OIDC token.

        - `jti: optional string or null`

          The presented token's unique identifier (its `jti` claim).

      - `requested_service_account_id: optional string or null`

        The service account the caller requested to authenticate as, e.g. "svac_01HXZ4...".

    - `organization_id: optional string or null`

      Organization ID this activity is associated with

    - `organization_uuid: optional string or null`

      Organization UUID where the activity occurred. Null when the activity is not tied to an organization (for example, login and logout events or calls to the Compliance API).

    - `request_id: optional string or null`

      The Anthropic API request identifier for correlation, e.g. "req_01HXZ4K7M9P2QR5T8V6W3Y1N0B".

    - `resources: optional array of object`

      The resources involved in the exchange.

      - `type: string`

        The kind of resource involved in the exchange.

      - `id: string`

        The identifier of the resource involved in the exchange.

    - `status: optional object or null`

      The outcome of the token exchange.

      - `outcome: string`

        Whether the token exchange succeeded or was denied. For an OAuth app's attempt, "success" means that the app authenticated, not that credentials were issued.

      - `detail: optional string or null`

        A human-readable explanation when the exchange did not succeed. May contain values copied verbatim from the presented token's header (e.g. kid, alg) and error text; treat as caller-supplied free text.

      - `reason: optional string or null`

        A short reason code when the exchange did not succeed.

  - `PlatformFederationIssuerArchived object`

    An OIDC federation issuer was archived.

    - `type: optional "platform_federation_issuer_archived"`

      default: platform_federation_issuer_archived

    - `actor: APIActor or UserActor or UnauthenticatedUserActor or 9 more`

      - `APIActor object`

        - `type: optional "api_actor"`

          default: api_actor

        - `api_key_id: string`

        - `ip_address: string`

        - `user_agent: string`

      - `UserActor object`

        - `type: optional "user_actor"`

          default: user_actor

        - `email_address: string`

          format: email

        - `ip_address: string`

        - `user_agent: string`

        - `user_id: string`

      - `UnauthenticatedUserActor object`

        - `type: optional "unauthenticated_user_actor"`

          default: unauthenticated_user_actor

        - `ip_address: string`

        - `user_agent: string`

        - `unauthenticated_email_address: optional string or null`

          format: email

      - `AnthropicActor object`

        - `type: optional "anthropic_actor"`

          default: anthropic_actor

        - `email_address: optional string or null`

          format: email

      - `SystemActor object`

        Automated background processing performed by Anthropic systems, acting
        without a user or customer credential.

        - `type: optional "system_actor"`

          default: system_actor

        - `service: optional string or null`

          Name of the automated process that performed the action, when known.

      - `AgentActor object`

        An agent acting under its own identity rather than a user's.

        - `type: optional "agent_actor"`

          default: agent_actor

        - `agent_id: string`

          The agent's ID, such as "cagt_01HX...".

      - `AdminAPIKeyActor object`

        - `type: optional "admin_api_key_actor"`

          default: admin_api_key_actor

        - `admin_api_key_id: string`

        - `ip_address: string`

        - `user_agent: string`

      - `ServiceAccountActor object`

        - `type: optional "service_account_actor"`

          default: service_account_actor

        - `ip_address: string`

        - `service_account_id: string`

        - `user_agent: string`

      - `ScimDirectorySyncActor object`

        - `type: optional "scim_directory_sync_actor"`

          default: scim_directory_sync_actor

        - `directory_id: string`

        - `workos_event_id: string`

        - `idp_connection_type: optional string or null`

      - `FederatedIdentityActor object`

        A federated external workload authenticated via a verified OIDC token.

        Carries the verified issuer, subject, and audience claims from the
        presented JWT.

        - `type: optional "federated_identity_actor"`

          default: federated_identity_actor

        - `issuer: string`

        - `subject: string`

        - `audience: optional array of string`

        - `ip_address: optional string or null`

        - `user_agent: optional string or null`

      - `FederatedActor object`

        An external identity asserted by a trusted provider — a cloud-provider
        gateway or a customer-registered federation issuer — acting without an
        Anthropic-provisioned account or service account.

        - `type: optional "federated_actor"`

          default: federated_actor

        - `provider: Aws or Azure or Gcp or Oidc`

          - `Aws object`

            Asserting party: the AWS account the organization is bound to.

            - `type: optional "aws"`

              default: aws

            - `account_id: string`

            - `signed_principal: string`

              The AWS-signed ARN of the IAM principal that requested the token.

          - `Azure object`

            Asserting party: the Azure subscription the organization is bound to.

            - `type: optional "azure"`

              default: azure

            - `subscription_id: string`

          - `Gcp object`

            Asserting party: the GCP project the organization is bound to.

            - `type: optional "gcp"`

              default: gcp

            - `project_number: string`

          - `Oidc object`

            Asserting party: a customer-registered OIDC federation issuer.

            - `type: optional "oidc"`

              default: oidc

            - `issuer: optional string or null`

              The federation issuer's URL. Null when the presented credential failed verification.

        - `ip_address: optional string or null`

        - `subject: optional string or null`

          The provider's verified identifier for the caller; its form depends on the provider.

        - `user_agent: optional string or null`

      - `AttestedDeviceActor object`

        An attested mobile device authenticated via Apple App Attest.

        - `type: optional "attested_device_actor"`

          default: attested_device_actor

        - `external_client_id: string`

        - `kid_hash: string`

        - `ip_address: optional string or null`

        - `user_agent: optional string or null`

    - `federation_issuer_id: string`

      Tagged ID of the archived issuer

    - `id: optional string`

      Unique identifier for the activity e.g. 'activity_abcd1234'

    - `created_at: optional string`

      When this activity occurred.

      format: date-time

    - `organization_id: optional string or null`

      Organization ID this activity is associated with

    - `organization_uuid: optional string or null`

      Organization UUID where the activity occurred. Null when the activity is not tied to an organization (for example, login and logout events or calls to the Compliance API).

  - `PlatformFederationIssuerCreated object`

    An OIDC federation issuer was created, registering an external identity provider that federation rules can trust for workload authentication.

    - `type: optional "platform_federation_issuer_created"`

      default: platform_federation_issuer_created

    - `actor: APIActor or UserActor or UnauthenticatedUserActor or 9 more`

      - `APIActor object`

        - `type: optional "api_actor"`

          default: api_actor

        - `api_key_id: string`

        - `ip_address: string`

        - `user_agent: string`

      - `UserActor object`

        - `type: optional "user_actor"`

          default: user_actor

        - `email_address: string`

          format: email

        - `ip_address: string`

        - `user_agent: string`

        - `user_id: string`

      - `UnauthenticatedUserActor object`

        - `type: optional "unauthenticated_user_actor"`

          default: unauthenticated_user_actor

        - `ip_address: string`

        - `user_agent: string`

        - `unauthenticated_email_address: optional string or null`

          format: email

      - `AnthropicActor object`

        - `type: optional "anthropic_actor"`

          default: anthropic_actor

        - `email_address: optional string or null`

          format: email

      - `SystemActor object`

        Automated background processing performed by Anthropic systems, acting
        without a user or customer credential.

        - `type: optional "system_actor"`

          default: system_actor

        - `service: optional string or null`

          Name of the automated process that performed the action, when known.

      - `AgentActor object`

        An agent acting under its own identity rather than a user's.

        - `type: optional "agent_actor"`

          default: agent_actor

        - `agent_id: string`

          The agent's ID, such as "cagt_01HX...".

      - `AdminAPIKeyActor object`

        - `type: optional "admin_api_key_actor"`

          default: admin_api_key_actor

        - `admin_api_key_id: string`

        - `ip_address: string`

        - `user_agent: string`

      - `ServiceAccountActor object`

        - `type: optional "service_account_actor"`

          default: service_account_actor

        - `ip_address: string`

        - `service_account_id: string`

        - `user_agent: string`

      - `ScimDirectorySyncActor object`

        - `type: optional "scim_directory_sync_actor"`

          default: scim_directory_sync_actor

        - `directory_id: string`

        - `workos_event_id: string`

        - `idp_connection_type: optional string or null`

      - `FederatedIdentityActor object`

        A federated external workload authenticated via a verified OIDC token.

        Carries the verified issuer, subject, and audience claims from the
        presented JWT.

        - `type: optional "federated_identity_actor"`

          default: federated_identity_actor

        - `issuer: string`

        - `subject: string`

        - `audience: optional array of string`

        - `ip_address: optional string or null`

        - `user_agent: optional string or null`

      - `FederatedActor object`

        An external identity asserted by a trusted provider — a cloud-provider
        gateway or a customer-registered federation issuer — acting without an
        Anthropic-provisioned account or service account.

        - `type: optional "federated_actor"`

          default: federated_actor

        - `provider: Aws or Azure or Gcp or Oidc`

          - `Aws object`

            Asserting party: the AWS account the organization is bound to.

            - `type: optional "aws"`

              default: aws

            - `account_id: string`

            - `signed_principal: string`

              The AWS-signed ARN of the IAM principal that requested the token.

          - `Azure object`

            Asserting party: the Azure subscription the organization is bound to.

            - `type: optional "azure"`

              default: azure

            - `subscription_id: string`

          - `Gcp object`

            Asserting party: the GCP project the organization is bound to.

            - `type: optional "gcp"`

              default: gcp

            - `project_number: string`

          - `Oidc object`

            Asserting party: a customer-registered OIDC federation issuer.

            - `type: optional "oidc"`

              default: oidc

            - `issuer: optional string or null`

              The federation issuer's URL. Null when the presented credential failed verification.

        - `ip_address: optional string or null`

        - `subject: optional string or null`

          The provider's verified identifier for the caller; its form depends on the provider.

        - `user_agent: optional string or null`

      - `AttestedDeviceActor object`

        An attested mobile device authenticated via Apple App Attest.

        - `type: optional "attested_device_actor"`

          default: attested_device_actor

        - `external_client_id: string`

        - `kid_hash: string`

        - `ip_address: optional string or null`

        - `user_agent: optional string or null`

    - `federation_issuer_id: string`

      Tagged ID of the created issuer, e.g. "fdis_..."

    - `issuer_url: string`

      URL of the external OIDC identity provider that was registered

    - `jwks_source: string`

      How the issuer's token-signing keys are obtained — typically "discovery" (the issuer's OIDC discovery document), "explicit_url" (a fixed JWKS URL), or "inline" (keys supplied directly at registration). An unrecognized source is recorded verbatim.

    - `id: optional string`

      Unique identifier for the activity e.g. 'activity_abcd1234'

    - `created_at: optional string`

      When this activity occurred.

      format: date-time

    - `discovery_base: optional string or null`

      Base URL for the OIDC discovery document, if a custom base was registered. Only present when jwks_source is "discovery".

    - `jwks_url: optional string or null`

      The fixed URL where the issuer publishes its token-signing keys. Only present when jwks_source is "explicit_url".

    - `organization_id: optional string or null`

      Organization ID this activity is associated with

    - `organization_uuid: optional string or null`

      Organization UUID where the activity occurred. Null when the activity is not tied to an organization (for example, login and logout events or calls to the Compliance API).

  - `PlatformFederationIssuerUpdated object`

    An OIDC federation issuer was updated.

    - `type: optional "platform_federation_issuer_updated"`

      default: platform_federation_issuer_updated

    - `actor: APIActor or UserActor or UnauthenticatedUserActor or 9 more`

      - `APIActor object`

        - `type: optional "api_actor"`

          default: api_actor

        - `api_key_id: string`

        - `ip_address: string`

        - `user_agent: string`

      - `UserActor object`

        - `type: optional "user_actor"`

          default: user_actor

        - `email_address: string`

          format: email

        - `ip_address: string`

        - `user_agent: string`

        - `user_id: string`

      - `UnauthenticatedUserActor object`

        - `type: optional "unauthenticated_user_actor"`

          default: unauthenticated_user_actor

        - `ip_address: string`

        - `user_agent: string`

        - `unauthenticated_email_address: optional string or null`

          format: email

      - `AnthropicActor object`

        - `type: optional "anthropic_actor"`

          default: anthropic_actor

        - `email_address: optional string or null`

          format: email

      - `SystemActor object`

        Automated background processing performed by Anthropic systems, acting
        without a user or customer credential.

        - `type: optional "system_actor"`

          default: system_actor

        - `service: optional string or null`

          Name of the automated process that performed the action, when known.

      - `AgentActor object`

        An agent acting under its own identity rather than a user's.

        - `type: optional "agent_actor"`

          default: agent_actor

        - `agent_id: string`

          The agent's ID, such as "cagt_01HX...".

      - `AdminAPIKeyActor object`

        - `type: optional "admin_api_key_actor"`

          default: admin_api_key_actor

        - `admin_api_key_id: string`

        - `ip_address: string`

        - `user_agent: string`

      - `ServiceAccountActor object`

        - `type: optional "service_account_actor"`

          default: service_account_actor

        - `ip_address: string`

        - `service_account_id: string`

        - `user_agent: string`

      - `ScimDirectorySyncActor object`

        - `type: optional "scim_directory_sync_actor"`

          default: scim_directory_sync_actor

        - `directory_id: string`

        - `workos_event_id: string`

        - `idp_connection_type: optional string or null`

      - `FederatedIdentityActor object`

        A federated external workload authenticated via a verified OIDC token.

        Carries the verified issuer, subject, and audience claims from the
        presented JWT.

        - `type: optional "federated_identity_actor"`

          default: federated_identity_actor

        - `issuer: string`

        - `subject: string`

        - `audience: optional array of string`

        - `ip_address: optional string or null`

        - `user_agent: optional string or null`

      - `FederatedActor object`

        An external identity asserted by a trusted provider — a cloud-provider
        gateway or a customer-registered federation issuer — acting without an
        Anthropic-provisioned account or service account.

        - `type: optional "federated_actor"`

          default: federated_actor

        - `provider: Aws or Azure or Gcp or Oidc`

          - `Aws object`

            Asserting party: the AWS account the organization is bound to.

            - `type: optional "aws"`

              default: aws

            - `account_id: string`

            - `signed_principal: string`

              The AWS-signed ARN of the IAM principal that requested the token.

          - `Azure object`

            Asserting party: the Azure subscription the organization is bound to.

            - `type: optional "azure"`

              default: azure

            - `subscription_id: string`

          - `Gcp object`

            Asserting party: the GCP project the organization is bound to.

            - `type: optional "gcp"`

              default: gcp

            - `project_number: string`

          - `Oidc object`

            Asserting party: a customer-registered OIDC federation issuer.

            - `type: optional "oidc"`

              default: oidc

            - `issuer: optional string or null`

              The federation issuer's URL. Null when the presented credential failed verification.

        - `ip_address: optional string or null`

        - `subject: optional string or null`

          The provider's verified identifier for the caller; its form depends on the provider.

        - `user_agent: optional string or null`

      - `AttestedDeviceActor object`

        An attested mobile device authenticated via Apple App Attest.

        - `type: optional "attested_device_actor"`

          default: attested_device_actor

        - `external_client_id: string`

        - `kid_hash: string`

        - `ip_address: optional string or null`

        - `user_agent: optional string or null`

    - `federation_issuer_id: string`

      Tagged ID of the updated issuer

    - `id: optional string`

      Unique identifier for the activity e.g. 'activity_abcd1234'

    - `created_at: optional string`

      When this activity occurred.

      format: date-time

    - `organization_id: optional string or null`

      Organization ID this activity is associated with

    - `organization_uuid: optional string or null`

      Organization UUID where the activity occurred. Null when the activity is not tied to an organization (for example, login and logout events or calls to the Compliance API).

    - `updates: optional array of object`

      The field-level changes applied in this update

      - `type: "ca_cert_pem_sha256" or "check_jti" or "discovery_base" or 8 more`

        The OIDC federation issuer field that changed

        - `"ca_cert_pem_sha256"`

        - `"check_jti"`

        - `"discovery_base"`

        - `"issuer_url"`

        - `"jwks_keys_sha256"`

        - `"jwks_polling_disabled_at"`

        - `"jwks_source"`

        - `"jwks_url"`

        - `"max_jwt_lifetime_seconds"`

        - `"name"`

        - `"unspecified"`

      - `current_value: string`

        Field value immediately after this change

      - `previous_value: string`

        Field value immediately before this change

  - `PlatformFederationRuleArchived object`

    An OIDC federation rule was archived.

    - `type: optional "platform_federation_rule_archived"`

      default: platform_federation_rule_archived

    - `actor: APIActor or UserActor or UnauthenticatedUserActor or 9 more`

      - `APIActor object`

        - `type: optional "api_actor"`

          default: api_actor

        - `api_key_id: string`

        - `ip_address: string`

        - `user_agent: string`

      - `UserActor object`

        - `type: optional "user_actor"`

          default: user_actor

        - `email_address: string`

          format: email

        - `ip_address: string`

        - `user_agent: string`

        - `user_id: string`

      - `UnauthenticatedUserActor object`

        - `type: optional "unauthenticated_user_actor"`

          default: unauthenticated_user_actor

        - `ip_address: string`

        - `user_agent: string`

        - `unauthenticated_email_address: optional string or null`

          format: email

      - `AnthropicActor object`

        - `type: optional "anthropic_actor"`

          default: anthropic_actor

        - `email_address: optional string or null`

          format: email

      - `SystemActor object`

        Automated background processing performed by Anthropic systems, acting
        without a user or customer credential.

        - `type: optional "system_actor"`

          default: system_actor

        - `service: optional string or null`

          Name of the automated process that performed the action, when known.

      - `AgentActor object`

        An agent acting under its own identity rather than a user's.

        - `type: optional "agent_actor"`

          default: agent_actor

        - `agent_id: string`

          The agent's ID, such as "cagt_01HX...".

      - `AdminAPIKeyActor object`

        - `type: optional "admin_api_key_actor"`

          default: admin_api_key_actor

        - `admin_api_key_id: string`

        - `ip_address: string`

        - `user_agent: string`

      - `ServiceAccountActor object`

        - `type: optional "service_account_actor"`

          default: service_account_actor

        - `ip_address: string`

        - `service_account_id: string`

        - `user_agent: string`

      - `ScimDirectorySyncActor object`

        - `type: optional "scim_directory_sync_actor"`

          default: scim_directory_sync_actor

        - `directory_id: string`

        - `workos_event_id: string`

        - `idp_connection_type: optional string or null`

      - `FederatedIdentityActor object`

        A federated external workload authenticated via a verified OIDC token.

        Carries the verified issuer, subject, and audience claims from the
        presented JWT.

        - `type: optional "federated_identity_actor"`

          default: federated_identity_actor

        - `issuer: string`

        - `subject: string`

        - `audience: optional array of string`

        - `ip_address: optional string or null`

        - `user_agent: optional string or null`

      - `FederatedActor object`

        An external identity asserted by a trusted provider — a cloud-provider
        gateway or a customer-registered federation issuer — acting without an
        Anthropic-provisioned account or service account.

        - `type: optional "federated_actor"`

          default: federated_actor

        - `provider: Aws or Azure or Gcp or Oidc`

          - `Aws object`

            Asserting party: the AWS account the organization is bound to.

            - `type: optional "aws"`

              default: aws

            - `account_id: string`

            - `signed_principal: string`

              The AWS-signed ARN of the IAM principal that requested the token.

          - `Azure object`

            Asserting party: the Azure subscription the organization is bound to.

            - `type: optional "azure"`

              default: azure

            - `subscription_id: string`

          - `Gcp object`

            Asserting party: the GCP project the organization is bound to.

            - `type: optional "gcp"`

              default: gcp

            - `project_number: string`

          - `Oidc object`

            Asserting party: a customer-registered OIDC federation issuer.

            - `type: optional "oidc"`

              default: oidc

            - `issuer: optional string or null`

              The federation issuer's URL. Null when the presented credential failed verification.

        - `ip_address: optional string or null`

        - `subject: optional string or null`

          The provider's verified identifier for the caller; its form depends on the provider.

        - `user_agent: optional string or null`

      - `AttestedDeviceActor object`

        An attested mobile device authenticated via Apple App Attest.

        - `type: optional "attested_device_actor"`

          default: attested_device_actor

        - `external_client_id: string`

        - `kid_hash: string`

        - `ip_address: optional string or null`

        - `user_agent: optional string or null`

    - `federation_rule_id: string`

      Tagged ID of the archived rule

    - `id: optional string`

      Unique identifier for the activity e.g. 'activity_abcd1234'

    - `created_at: optional string`

      When this activity occurred.

      format: date-time

    - `organization_id: optional string or null`

      Organization ID this activity is associated with

    - `organization_uuid: optional string or null`

      Organization UUID where the activity occurred. Null when the activity is not tied to an organization (for example, login and logout events or calls to the Compliance API).

  - `PlatformFederationRuleCreated object`

    An OIDC federation rule was created, allowing tokens from a federation issuer to authenticate as a service account, a user or an OAuth app. Rules may additionally match on token claims or a condition expression, which are not included in this event.

    - `type: optional "platform_federation_rule_created"`

      default: platform_federation_rule_created

    - `actor: APIActor or UserActor or UnauthenticatedUserActor or 9 more`

      - `APIActor object`

        - `type: optional "api_actor"`

          default: api_actor

        - `api_key_id: string`

        - `ip_address: string`

        - `user_agent: string`

      - `UserActor object`

        - `type: optional "user_actor"`

          default: user_actor

        - `email_address: string`

          format: email

        - `ip_address: string`

        - `user_agent: string`

        - `user_id: string`

      - `UnauthenticatedUserActor object`

        - `type: optional "unauthenticated_user_actor"`

          default: unauthenticated_user_actor

        - `ip_address: string`

        - `user_agent: string`

        - `unauthenticated_email_address: optional string or null`

          format: email

      - `AnthropicActor object`

        - `type: optional "anthropic_actor"`

          default: anthropic_actor

        - `email_address: optional string or null`

          format: email

      - `SystemActor object`

        Automated background processing performed by Anthropic systems, acting
        without a user or customer credential.

        - `type: optional "system_actor"`

          default: system_actor

        - `service: optional string or null`

          Name of the automated process that performed the action, when known.

      - `AgentActor object`

        An agent acting under its own identity rather than a user's.

        - `type: optional "agent_actor"`

          default: agent_actor

        - `agent_id: string`

          The agent's ID, such as "cagt_01HX...".

      - `AdminAPIKeyActor object`

        - `type: optional "admin_api_key_actor"`

          default: admin_api_key_actor

        - `admin_api_key_id: string`

        - `ip_address: string`

        - `user_agent: string`

      - `ServiceAccountActor object`

        - `type: optional "service_account_actor"`

          default: service_account_actor

        - `ip_address: string`

        - `service_account_id: string`

        - `user_agent: string`

      - `ScimDirectorySyncActor object`

        - `type: optional "scim_directory_sync_actor"`

          default: scim_directory_sync_actor

        - `directory_id: string`

        - `workos_event_id: string`

        - `idp_connection_type: optional string or null`

      - `FederatedIdentityActor object`

        A federated external workload authenticated via a verified OIDC token.

        Carries the verified issuer, subject, and audience claims from the
        presented JWT.

        - `type: optional "federated_identity_actor"`

          default: federated_identity_actor

        - `issuer: string`

        - `subject: string`

        - `audience: optional array of string`

        - `ip_address: optional string or null`

        - `user_agent: optional string or null`

      - `FederatedActor object`

        An external identity asserted by a trusted provider — a cloud-provider
        gateway or a customer-registered federation issuer — acting without an
        Anthropic-provisioned account or service account.

        - `type: optional "federated_actor"`

          default: federated_actor

        - `provider: Aws or Azure or Gcp or Oidc`

          - `Aws object`

            Asserting party: the AWS account the organization is bound to.

            - `type: optional "aws"`

              default: aws

            - `account_id: string`

            - `signed_principal: string`

              The AWS-signed ARN of the IAM principal that requested the token.

          - `Azure object`

            Asserting party: the Azure subscription the organization is bound to.

            - `type: optional "azure"`

              default: azure

            - `subscription_id: string`

          - `Gcp object`

            Asserting party: the GCP project the organization is bound to.

            - `type: optional "gcp"`

              default: gcp

            - `project_number: string`

          - `Oidc object`

            Asserting party: a customer-registered OIDC federation issuer.

            - `type: optional "oidc"`

              default: oidc

            - `issuer: optional string or null`

              The federation issuer's URL. Null when the presented credential failed verification.

        - `ip_address: optional string or null`

        - `subject: optional string or null`

          The provider's verified identifier for the caller; its form depends on the provider.

        - `user_agent: optional string or null`

      - `AttestedDeviceActor object`

        An attested mobile device authenticated via Apple App Attest.

        - `type: optional "attested_device_actor"`

          default: attested_device_actor

        - `external_client_id: string`

        - `kid_hash: string`

        - `ip_address: optional string or null`

        - `user_agent: optional string or null`

    - `applies_to_all_workspaces: boolean`

      Whether the rule applies to all workspaces in the organization.

    - `federation_issuer_id: string`

      Tagged ID of the federation issuer the rule trusts

    - `federation_rule_id: string`

      Tagged ID of the created rule, e.g. "fdrl_..."

    - `oauth_scope: string`

      Space-separated OAuth scopes that tokens minted through the rule carry, e.g. "workspace:inference" or "org:admin". Empty when target_type is "oauth_app": such a rule issues no tokens.

    - `target_type: string`

      What the rule authenticates as — typically "service_account", "user" or "oauth_app". An unrecognized kind is recorded verbatim.

    - `id: optional string`

      Unique identifier for the activity e.g. 'activity_abcd1234'

    - `created_at: optional string`

      When this activity occurred.

      format: date-time

    - `match_audience: optional string or null`

      Token audience the rule matches, if one was set.

    - `match_subject_prefix: optional string or null`

      Matcher for the token's `sub` claim, if one was set: exact match unless the value ends with `*`, which makes it a prefix match. An empty value matches any subject. Example: "repo:acme/*".

    - `oauth_app_id: optional string or null`

      Tagged ID of the OAuth app the rule targets, e.g. "clid_...". Only present when target_type is "oauth_app".

    - `organization_id: optional string or null`

      Organization ID this activity is associated with

    - `organization_uuid: optional string or null`

      Organization UUID where the activity occurred. Null when the activity is not tied to an organization (for example, login and logout events or calls to the Compliance API).

    - `target_id: optional string or null`

      Tagged ID of the service account the rule authenticates as, e.g. "svac_...". Absent when target_type is "user": user rules identify the target by token-claim lookup rather than a fixed ID. Also absent when target_type is "oauth_app": oauth_app_id names the app.

    - `target_lookup_attr: optional string or null`

      Name of the rule attribute whose value resolves the target user. Only present when target_type is "user".

    - `workspace_id: optional string or null`

      Tagged ID of the workspace the rule references, if one was set. May be set alongside applies_to_all_workspaces, which takes precedence: the rule then covers every workspace in the organization.

  - `PlatformFederationRuleUpdated object`

    An OIDC federation rule was updated.

    - `type: optional "platform_federation_rule_updated"`

      default: platform_federation_rule_updated

    - `actor: APIActor or UserActor or UnauthenticatedUserActor or 9 more`

      - `APIActor object`

        - `type: optional "api_actor"`

          default: api_actor

        - `api_key_id: string`

        - `ip_address: string`

        - `user_agent: string`

      - `UserActor object`

        - `type: optional "user_actor"`

          default: user_actor

        - `email_address: string`

          format: email

        - `ip_address: string`

        - `user_agent: string`

        - `user_id: string`

      - `UnauthenticatedUserActor object`

        - `type: optional "unauthenticated_user_actor"`

          default: unauthenticated_user_actor

        - `ip_address: string`

        - `user_agent: string`

        - `unauthenticated_email_address: optional string or null`

          format: email

      - `AnthropicActor object`

        - `type: optional "anthropic_actor"`

          default: anthropic_actor

        - `email_address: optional string or null`

          format: email

      - `SystemActor object`

        Automated background processing performed by Anthropic systems, acting
        without a user or customer credential.

        - `type: optional "system_actor"`

          default: system_actor

        - `service: optional string or null`

          Name of the automated process that performed the action, when known.

      - `AgentActor object`

        An agent acting under its own identity rather than a user's.

        - `type: optional "agent_actor"`

          default: agent_actor

        - `agent_id: string`

          The agent's ID, such as "cagt_01HX...".

      - `AdminAPIKeyActor object`

        - `type: optional "admin_api_key_actor"`

          default: admin_api_key_actor

        - `admin_api_key_id: string`

        - `ip_address: string`

        - `user_agent: string`

      - `ServiceAccountActor object`

        - `type: optional "service_account_actor"`

          default: service_account_actor

        - `ip_address: string`

        - `service_account_id: string`

        - `user_agent: string`

      - `ScimDirectorySyncActor object`

        - `type: optional "scim_directory_sync_actor"`

          default: scim_directory_sync_actor

        - `directory_id: string`

        - `workos_event_id: string`

        - `idp_connection_type: optional string or null`

      - `FederatedIdentityActor object`

        A federated external workload authenticated via a verified OIDC token.

        Carries the verified issuer, subject, and audience claims from the
        presented JWT.

        - `type: optional "federated_identity_actor"`

          default: federated_identity_actor

        - `issuer: string`

        - `subject: string`

        - `audience: optional array of string`

        - `ip_address: optional string or null`

        - `user_agent: optional string or null`

      - `FederatedActor object`

        An external identity asserted by a trusted provider — a cloud-provider
        gateway or a customer-registered federation issuer — acting without an
        Anthropic-provisioned account or service account.

        - `type: optional "federated_actor"`

          default: federated_actor

        - `provider: Aws or Azure or Gcp or Oidc`

          - `Aws object`

            Asserting party: the AWS account the organization is bound to.

            - `type: optional "aws"`

              default: aws

            - `account_id: string`

            - `signed_principal: string`

              The AWS-signed ARN of the IAM principal that requested the token.

          - `Azure object`

            Asserting party: the Azure subscription the organization is bound to.

            - `type: optional "azure"`

              default: azure

            - `subscription_id: string`

          - `Gcp object`

            Asserting party: the GCP project the organization is bound to.

            - `type: optional "gcp"`

              default: gcp

            - `project_number: string`

          - `Oidc object`

            Asserting party: a customer-registered OIDC federation issuer.

            - `type: optional "oidc"`

              default: oidc

            - `issuer: optional string or null`

              The federation issuer's URL. Null when the presented credential failed verification.

        - `ip_address: optional string or null`

        - `subject: optional string or null`

          The provider's verified identifier for the caller; its form depends on the provider.

        - `user_agent: optional string or null`

      - `AttestedDeviceActor object`

        An attested mobile device authenticated via Apple App Attest.

        - `type: optional "attested_device_actor"`

          default: attested_device_actor

        - `external_client_id: string`

        - `kid_hash: string`

        - `ip_address: optional string or null`

        - `user_agent: optional string or null`

    - `federation_rule_id: string`

      Tagged ID of the updated rule

    - `id: optional string`

      Unique identifier for the activity e.g. 'activity_abcd1234'

    - `created_at: optional string`

      When this activity occurred.

      format: date-time

    - `organization_id: optional string or null`

      Organization ID this activity is associated with

    - `organization_uuid: optional string or null`

      Organization UUID where the activity occurred. Null when the activity is not tied to an organization (for example, login and logout events or calls to the Compliance API).

    - `updates: optional array of object`

      The field-level changes applied in this update

      - `type: "applies_to_all_workspaces" or "attributes" or "description" or 12 more`

        The OIDC federation rule field that changed

        - `"applies_to_all_workspaces"`

        - `"attributes"`

        - `"description"`

        - `"match_audience"`

        - `"match_claims"`

        - `"match_condition"`

        - `"match_subject_prefix"`

        - `"name"`

        - `"oauth_scope"`

        - `"target_id"`

        - `"target_lookup_attr"`

        - `"target_type"`

        - `"token_lifetime_seconds"`

        - `"unspecified"`

        - `"workspace_id"`

      - `current_value: string`

        Field value immediately after this change

      - `previous_value: string`

        Field value immediately before this change

  - `PlatformFederationRuleWorkspaceAdded object`

    A federation rule was enabled for a workspace.

    - `type: optional "platform_federation_rule_workspace_added"`

      default: platform_federation_rule_workspace_added

    - `actor: APIActor or UserActor or UnauthenticatedUserActor or 9 more`

      - `APIActor object`

        - `type: optional "api_actor"`

          default: api_actor

        - `api_key_id: string`

        - `ip_address: string`

        - `user_agent: string`

      - `UserActor object`

        - `type: optional "user_actor"`

          default: user_actor

        - `email_address: string`

          format: email

        - `ip_address: string`

        - `user_agent: string`

        - `user_id: string`

      - `UnauthenticatedUserActor object`

        - `type: optional "unauthenticated_user_actor"`

          default: unauthenticated_user_actor

        - `ip_address: string`

        - `user_agent: string`

        - `unauthenticated_email_address: optional string or null`

          format: email

      - `AnthropicActor object`

        - `type: optional "anthropic_actor"`

          default: anthropic_actor

        - `email_address: optional string or null`

          format: email

      - `SystemActor object`

        Automated background processing performed by Anthropic systems, acting
        without a user or customer credential.

        - `type: optional "system_actor"`

          default: system_actor

        - `service: optional string or null`

          Name of the automated process that performed the action, when known.

      - `AgentActor object`

        An agent acting under its own identity rather than a user's.

        - `type: optional "agent_actor"`

          default: agent_actor

        - `agent_id: string`

          The agent's ID, such as "cagt_01HX...".

      - `AdminAPIKeyActor object`

        - `type: optional "admin_api_key_actor"`

          default: admin_api_key_actor

        - `admin_api_key_id: string`

        - `ip_address: string`

        - `user_agent: string`

      - `ServiceAccountActor object`

        - `type: optional "service_account_actor"`

          default: service_account_actor

        - `ip_address: string`

        - `service_account_id: string`

        - `user_agent: string`

      - `ScimDirectorySyncActor object`

        - `type: optional "scim_directory_sync_actor"`

          default: scim_directory_sync_actor

        - `directory_id: string`

        - `workos_event_id: string`

        - `idp_connection_type: optional string or null`

      - `FederatedIdentityActor object`

        A federated external workload authenticated via a verified OIDC token.

        Carries the verified issuer, subject, and audience claims from the
        presented JWT.

        - `type: optional "federated_identity_actor"`

          default: federated_identity_actor

        - `issuer: string`

        - `subject: string`

        - `audience: optional array of string`

        - `ip_address: optional string or null`

        - `user_agent: optional string or null`

      - `FederatedActor object`

        An external identity asserted by a trusted provider — a cloud-provider
        gateway or a customer-registered federation issuer — acting without an
        Anthropic-provisioned account or service account.

        - `type: optional "federated_actor"`

          default: federated_actor

        - `provider: Aws or Azure or Gcp or Oidc`

          - `Aws object`

            Asserting party: the AWS account the organization is bound to.

            - `type: optional "aws"`

              default: aws

            - `account_id: string`

            - `signed_principal: string`

              The AWS-signed ARN of the IAM principal that requested the token.

          - `Azure object`

            Asserting party: the Azure subscription the organization is bound to.

            - `type: optional "azure"`

              default: azure

            - `subscription_id: string`

          - `Gcp object`

            Asserting party: the GCP project the organization is bound to.

            - `type: optional "gcp"`

              default: gcp

            - `project_number: string`

          - `Oidc object`

            Asserting party: a customer-registered OIDC federation issuer.

            - `type: optional "oidc"`

              default: oidc

            - `issuer: optional string or null`

              The federation issuer's URL. Null when the presented credential failed verification.

        - `ip_address: optional string or null`

        - `subject: optional string or null`

          The provider's verified identifier for the caller; its form depends on the provider.

        - `user_agent: optional string or null`

      - `AttestedDeviceActor object`

        An attested mobile device authenticated via Apple App Attest.

        - `type: optional "attested_device_actor"`

          default: attested_device_actor

        - `external_client_id: string`

        - `kid_hash: string`

        - `ip_address: optional string or null`

        - `user_agent: optional string or null`

    - `federation_rule_id: string`

      Tagged ID of the federation rule

    - `workspace_id: string`

      Tagged ID of the workspace the rule was enabled for

    - `id: optional string`

      Unique identifier for the activity e.g. 'activity_abcd1234'

    - `created_at: optional string`

      When this activity occurred.

      format: date-time

    - `organization_id: optional string or null`

      Organization ID this activity is associated with

    - `organization_uuid: optional string or null`

      Organization UUID where the activity occurred. Null when the activity is not tied to an organization (for example, login and logout events or calls to the Compliance API).

  - `PlatformFederationRuleWorkspaceRemoved object`

    A federation rule was disabled for a workspace.

    - `type: optional "platform_federation_rule_workspace_removed"`

      default: platform_federation_rule_workspace_removed

    - `actor: APIActor or UserActor or UnauthenticatedUserActor or 9 more`

      - `APIActor object`

        - `type: optional "api_actor"`

          default: api_actor

        - `api_key_id: string`

        - `ip_address: string`

        - `user_agent: string`

      - `UserActor object`

        - `type: optional "user_actor"`

          default: user_actor

        - `email_address: string`

          format: email

        - `ip_address: string`

        - `user_agent: string`

        - `user_id: string`

      - `UnauthenticatedUserActor object`

        - `type: optional "unauthenticated_user_actor"`

          default: unauthenticated_user_actor

        - `ip_address: string`

        - `user_agent: string`

        - `unauthenticated_email_address: optional string or null`

          format: email

      - `AnthropicActor object`

        - `type: optional "anthropic_actor"`

          default: anthropic_actor

        - `email_address: optional string or null`

          format: email

      - `SystemActor object`

        Automated background processing performed by Anthropic systems, acting
        without a user or customer credential.

        - `type: optional "system_actor"`

          default: system_actor

        - `service: optional string or null`

          Name of the automated process that performed the action, when known.

      - `AgentActor object`

        An agent acting under its own identity rather than a user's.

        - `type: optional "agent_actor"`

          default: agent_actor

        - `agent_id: string`

          The agent's ID, such as "cagt_01HX...".

      - `AdminAPIKeyActor object`

        - `type: optional "admin_api_key_actor"`

          default: admin_api_key_actor

        - `admin_api_key_id: string`

        - `ip_address: string`

        - `user_agent: string`

      - `ServiceAccountActor object`

        - `type: optional "service_account_actor"`

          default: service_account_actor

        - `ip_address: string`

        - `service_account_id: string`

        - `user_agent: string`

      - `ScimDirectorySyncActor object`

        - `type: optional "scim_directory_sync_actor"`

          default: scim_directory_sync_actor

        - `directory_id: string`

        - `workos_event_id: string`

        - `idp_connection_type: optional string or null`

      - `FederatedIdentityActor object`

        A federated external workload authenticated via a verified OIDC token.

        Carries the verified issuer, subject, and audience claims from the
        presented JWT.

        - `type: optional "federated_identity_actor"`

          default: federated_identity_actor

        - `issuer: string`

        - `subject: string`

        - `audience: optional array of string`

        - `ip_address: optional string or null`

        - `user_agent: optional string or null`

      - `FederatedActor object`

        An external identity asserted by a trusted provider — a cloud-provider
        gateway or a customer-registered federation issuer — acting without an
        Anthropic-provisioned account or service account.

        - `type: optional "federated_actor"`

          default: federated_actor

        - `provider: Aws or Azure or Gcp or Oidc`

          - `Aws object`

            Asserting party: the AWS account the organization is bound to.

            - `type: optional "aws"`

              default: aws

            - `account_id: string`

            - `signed_principal: string`

              The AWS-signed ARN of the IAM principal that requested the token.

          - `Azure object`

            Asserting party: the Azure subscription the organization is bound to.

            - `type: optional "azure"`

              default: azure

            - `subscription_id: string`

          - `Gcp object`

            Asserting party: the GCP project the organization is bound to.

            - `type: optional "gcp"`

              default: gcp

            - `project_number: string`

          - `Oidc object`

            Asserting party: a customer-registered OIDC federation issuer.

            - `type: optional "oidc"`

              default: oidc

            - `issuer: optional string or null`

              The federation issuer's URL. Null when the presented credential failed verification.

        - `ip_address: optional string or null`

        - `subject: optional string or null`

          The provider's verified identifier for the caller; its form depends on the provider.

        - `user_agent: optional string or null`

      - `AttestedDeviceActor object`

        An attested mobile device authenticated via Apple App Attest.

        - `type: optional "attested_device_actor"`

          default: attested_device_actor

        - `external_client_id: string`

        - `kid_hash: string`

        - `ip_address: optional string or null`

        - `user_agent: optional string or null`

    - `federation_rule_id: string`

      Tagged ID of the federation rule

    - `workspace_id: string`

      Tagged ID of the workspace the rule was disabled for

    - `id: optional string`

      Unique identifier for the activity e.g. 'activity_abcd1234'

    - `created_at: optional string`

      When this activity occurred.

      format: date-time

    - `organization_id: optional string or null`

      Organization ID this activity is associated with

    - `organization_uuid: optional string or null`

      Organization UUID where the activity occurred. Null when the activity is not tied to an organization (for example, login and logout events or calls to the Compliance API).

  - `PlatformFileContentDownloaded object`

    Activity logged when file content is downloaded via GET /v1/files/{file_id}/content.

    - `type: optional "platform_file_content_downloaded"`

      default: platform_file_content_downloaded

    - `actor: APIActor or UserActor or UnauthenticatedUserActor or 9 more`

      - `APIActor object`

        - `type: optional "api_actor"`

          default: api_actor

        - `api_key_id: string`

        - `ip_address: string`

        - `user_agent: string`

      - `UserActor object`

        - `type: optional "user_actor"`

          default: user_actor

        - `email_address: string`

          format: email

        - `ip_address: string`

        - `user_agent: string`

        - `user_id: string`

      - `UnauthenticatedUserActor object`

        - `type: optional "unauthenticated_user_actor"`

          default: unauthenticated_user_actor

        - `ip_address: string`

        - `user_agent: string`

        - `unauthenticated_email_address: optional string or null`

          format: email

      - `AnthropicActor object`

        - `type: optional "anthropic_actor"`

          default: anthropic_actor

        - `email_address: optional string or null`

          format: email

      - `SystemActor object`

        Automated background processing performed by Anthropic systems, acting
        without a user or customer credential.

        - `type: optional "system_actor"`

          default: system_actor

        - `service: optional string or null`

          Name of the automated process that performed the action, when known.

      - `AgentActor object`

        An agent acting under its own identity rather than a user's.

        - `type: optional "agent_actor"`

          default: agent_actor

        - `agent_id: string`

          The agent's ID, such as "cagt_01HX...".

      - `AdminAPIKeyActor object`

        - `type: optional "admin_api_key_actor"`

          default: admin_api_key_actor

        - `admin_api_key_id: string`

        - `ip_address: string`

        - `user_agent: string`

      - `ServiceAccountActor object`

        - `type: optional "service_account_actor"`

          default: service_account_actor

        - `ip_address: string`

        - `service_account_id: string`

        - `user_agent: string`

      - `ScimDirectorySyncActor object`

        - `type: optional "scim_directory_sync_actor"`

          default: scim_directory_sync_actor

        - `directory_id: string`

        - `workos_event_id: string`

        - `idp_connection_type: optional string or null`

      - `FederatedIdentityActor object`

        A federated external workload authenticated via a verified OIDC token.

        Carries the verified issuer, subject, and audience claims from the
        presented JWT.

        - `type: optional "federated_identity_actor"`

          default: federated_identity_actor

        - `issuer: string`

        - `subject: string`

        - `audience: optional array of string`

        - `ip_address: optional string or null`

        - `user_agent: optional string or null`

      - `FederatedActor object`

        An external identity asserted by a trusted provider — a cloud-provider
        gateway or a customer-registered federation issuer — acting without an
        Anthropic-provisioned account or service account.

        - `type: optional "federated_actor"`

          default: federated_actor

        - `provider: Aws or Azure or Gcp or Oidc`

          - `Aws object`

            Asserting party: the AWS account the organization is bound to.

            - `type: optional "aws"`

              default: aws

            - `account_id: string`

            - `signed_principal: string`

              The AWS-signed ARN of the IAM principal that requested the token.

          - `Azure object`

            Asserting party: the Azure subscription the organization is bound to.

            - `type: optional "azure"`

              default: azure

            - `subscription_id: string`

          - `Gcp object`

            Asserting party: the GCP project the organization is bound to.

            - `type: optional "gcp"`

              default: gcp

            - `project_number: string`

          - `Oidc object`

            Asserting party: a customer-registered OIDC federation issuer.

            - `type: optional "oidc"`

              default: oidc

            - `issuer: optional string or null`

              The federation issuer's URL. Null when the presented credential failed verification.

        - `ip_address: optional string or null`

        - `subject: optional string or null`

          The provider's verified identifier for the caller; its form depends on the provider.

        - `user_agent: optional string or null`

      - `AttestedDeviceActor object`

        An attested mobile device authenticated via Apple App Attest.

        - `type: optional "attested_device_actor"`

          default: attested_device_actor

        - `external_client_id: string`

        - `kid_hash: string`

        - `ip_address: optional string or null`

        - `user_agent: optional string or null`

    - `file_id: string`

      The tagged ID of the downloaded file

    - `id: optional string`

      Unique identifier for the activity e.g. 'activity_abcd1234'

    - `created_at: optional string`

      When this activity occurred.

      format: date-time

    - `organization_id: optional string or null`

      Organization ID this activity is associated with

    - `organization_uuid: optional string or null`

      Organization UUID where the activity occurred. Null when the activity is not tied to an organization (for example, login and logout events or calls to the Compliance API).

  - `PlatformFileDeleted object`

    Activity logged when a file is deleted via DELETE /v1/files/{file_id}.

    - `type: optional "platform_file_deleted"`

      default: platform_file_deleted

    - `actor: APIActor or UserActor or UnauthenticatedUserActor or 9 more`

      - `APIActor object`

        - `type: optional "api_actor"`

          default: api_actor

        - `api_key_id: string`

        - `ip_address: string`

        - `user_agent: string`

      - `UserActor object`

        - `type: optional "user_actor"`

          default: user_actor

        - `email_address: string`

          format: email

        - `ip_address: string`

        - `user_agent: string`

        - `user_id: string`

      - `UnauthenticatedUserActor object`

        - `type: optional "unauthenticated_user_actor"`

          default: unauthenticated_user_actor

        - `ip_address: string`

        - `user_agent: string`

        - `unauthenticated_email_address: optional string or null`

          format: email

      - `AnthropicActor object`

        - `type: optional "anthropic_actor"`

          default: anthropic_actor

        - `email_address: optional string or null`

          format: email

      - `SystemActor object`

        Automated background processing performed by Anthropic systems, acting
        without a user or customer credential.

        - `type: optional "system_actor"`

          default: system_actor

        - `service: optional string or null`

          Name of the automated process that performed the action, when known.

      - `AgentActor object`

        An agent acting under its own identity rather than a user's.

        - `type: optional "agent_actor"`

          default: agent_actor

        - `agent_id: string`

          The agent's ID, such as "cagt_01HX...".

      - `AdminAPIKeyActor object`

        - `type: optional "admin_api_key_actor"`

          default: admin_api_key_actor

        - `admin_api_key_id: string`

        - `ip_address: string`

        - `user_agent: string`

      - `ServiceAccountActor object`

        - `type: optional "service_account_actor"`

          default: service_account_actor

        - `ip_address: string`

        - `service_account_id: string`

        - `user_agent: string`

      - `ScimDirectorySyncActor object`

        - `type: optional "scim_directory_sync_actor"`

          default: scim_directory_sync_actor

        - `directory_id: string`

        - `workos_event_id: string`

        - `idp_connection_type: optional string or null`

      - `FederatedIdentityActor object`

        A federated external workload authenticated via a verified OIDC token.

        Carries the verified issuer, subject, and audience claims from the
        presented JWT.

        - `type: optional "federated_identity_actor"`

          default: federated_identity_actor

        - `issuer: string`

        - `subject: string`

        - `audience: optional array of string`

        - `ip_address: optional string or null`

        - `user_agent: optional string or null`

      - `FederatedActor object`

        An external identity asserted by a trusted provider — a cloud-provider
        gateway or a customer-registered federation issuer — acting without an
        Anthropic-provisioned account or service account.

        - `type: optional "federated_actor"`

          default: federated_actor

        - `provider: Aws or Azure or Gcp or Oidc`

          - `Aws object`

            Asserting party: the AWS account the organization is bound to.

            - `type: optional "aws"`

              default: aws

            - `account_id: string`

            - `signed_principal: string`

              The AWS-signed ARN of the IAM principal that requested the token.

          - `Azure object`

            Asserting party: the Azure subscription the organization is bound to.

            - `type: optional "azure"`

              default: azure

            - `subscription_id: string`

          - `Gcp object`

            Asserting party: the GCP project the organization is bound to.

            - `type: optional "gcp"`

              default: gcp

            - `project_number: string`

          - `Oidc object`

            Asserting party: a customer-registered OIDC federation issuer.

            - `type: optional "oidc"`

              default: oidc

            - `issuer: optional string or null`

              The federation issuer's URL. Null when the presented credential failed verification.

        - `ip_address: optional string or null`

        - `subject: optional string or null`

          The provider's verified identifier for the caller; its form depends on the provider.

        - `user_agent: optional string or null`

      - `AttestedDeviceActor object`

        An attested mobile device authenticated via Apple App Attest.

        - `type: optional "attested_device_actor"`

          default: attested_device_actor

        - `external_client_id: string`

        - `kid_hash: string`

        - `ip_address: optional string or null`

        - `user_agent: optional string or null`

    - `file_id: string`

      The tagged ID of the deleted file

    - `id: optional string`

      Unique identifier for the activity e.g. 'activity_abcd1234'

    - `created_at: optional string`

      When this activity occurred.

      format: date-time

    - `organization_id: optional string or null`

      Organization ID this activity is associated with

    - `organization_uuid: optional string or null`

      Organization UUID where the activity occurred. Null when the activity is not tied to an organization (for example, login and logout events or calls to the Compliance API).

  - `PlatformFileUploaded object`

    Activity logged when a file is uploaded via POST /v1/files.

    - `type: optional "platform_file_uploaded"`

      default: platform_file_uploaded

    - `actor: APIActor or UserActor or UnauthenticatedUserActor or 9 more`

      - `APIActor object`

        - `type: optional "api_actor"`

          default: api_actor

        - `api_key_id: string`

        - `ip_address: string`

        - `user_agent: string`

      - `UserActor object`

        - `type: optional "user_actor"`

          default: user_actor

        - `email_address: string`

          format: email

        - `ip_address: string`

        - `user_agent: string`

        - `user_id: string`

      - `UnauthenticatedUserActor object`

        - `type: optional "unauthenticated_user_actor"`

          default: unauthenticated_user_actor

        - `ip_address: string`

        - `user_agent: string`

        - `unauthenticated_email_address: optional string or null`

          format: email

      - `AnthropicActor object`

        - `type: optional "anthropic_actor"`

          default: anthropic_actor

        - `email_address: optional string or null`

          format: email

      - `SystemActor object`

        Automated background processing performed by Anthropic systems, acting
        without a user or customer credential.

        - `type: optional "system_actor"`

          default: system_actor

        - `service: optional string or null`

          Name of the automated process that performed the action, when known.

      - `AgentActor object`

        An agent acting under its own identity rather than a user's.

        - `type: optional "agent_actor"`

          default: agent_actor

        - `agent_id: string`

          The agent's ID, such as "cagt_01HX...".

      - `AdminAPIKeyActor object`

        - `type: optional "admin_api_key_actor"`

          default: admin_api_key_actor

        - `admin_api_key_id: string`

        - `ip_address: string`

        - `user_agent: string`

      - `ServiceAccountActor object`

        - `type: optional "service_account_actor"`

          default: service_account_actor

        - `ip_address: string`

        - `service_account_id: string`

        - `user_agent: string`

      - `ScimDirectorySyncActor object`

        - `type: optional "scim_directory_sync_actor"`

          default: scim_directory_sync_actor

        - `directory_id: string`

        - `workos_event_id: string`

        - `idp_connection_type: optional string or null`

      - `FederatedIdentityActor object`

        A federated external workload authenticated via a verified OIDC token.

        Carries the verified issuer, subject, and audience claims from the
        presented JWT.

        - `type: optional "federated_identity_actor"`

          default: federated_identity_actor

        - `issuer: string`

        - `subject: string`

        - `audience: optional array of string`

        - `ip_address: optional string or null`

        - `user_agent: optional string or null`

      - `FederatedActor object`

        An external identity asserted by a trusted provider — a cloud-provider
        gateway or a customer-registered federation issuer — acting without an
        Anthropic-provisioned account or service account.

        - `type: optional "federated_actor"`

          default: federated_actor

        - `provider: Aws or Azure or Gcp or Oidc`

          - `Aws object`

            Asserting party: the AWS account the organization is bound to.

            - `type: optional "aws"`

              default: aws

            - `account_id: string`

            - `signed_principal: string`

              The AWS-signed ARN of the IAM principal that requested the token.

          - `Azure object`

            Asserting party: the Azure subscription the organization is bound to.

            - `type: optional "azure"`

              default: azure

            - `subscription_id: string`

          - `Gcp object`

            Asserting party: the GCP project the organization is bound to.

            - `type: optional "gcp"`

              default: gcp

            - `project_number: string`

          - `Oidc object`

            Asserting party: a customer-registered OIDC federation issuer.

            - `type: optional "oidc"`

              default: oidc

            - `issuer: optional string or null`

              The federation issuer's URL. Null when the presented credential failed verification.

        - `ip_address: optional string or null`

        - `subject: optional string or null`

          The provider's verified identifier for the caller; its form depends on the provider.

        - `user_agent: optional string or null`

      - `AttestedDeviceActor object`

        An attested mobile device authenticated via Apple App Attest.

        - `type: optional "attested_device_actor"`

          default: attested_device_actor

        - `external_client_id: string`

        - `kid_hash: string`

        - `ip_address: optional string or null`

        - `user_agent: optional string or null`

    - `file_id: string`

      The tagged ID of the uploaded file

    - `id: optional string`

      Unique identifier for the activity e.g. 'activity_abcd1234'

    - `created_at: optional string`

      When this activity occurred.

      format: date-time

    - `organization_id: optional string or null`

      Organization ID this activity is associated with

    - `organization_uuid: optional string or null`

      Organization UUID where the activity occurred. Null when the activity is not tied to an organization (for example, login and logout events or calls to the Compliance API).

    - `session_id: optional string or null`

      The tagged session ID (agent-api only)

  - `PlatformGoogleManagedProjectDataControlsUpdated object`

    The Google-managed data controls of a Google Cloud project were updated.

    - `type: optional "platform_google_managed_project_data_controls_updated"`

      default: platform_google_managed_project_data_controls_updated

    - `actor: APIActor or UserActor or UnauthenticatedUserActor or 9 more`

      - `APIActor object`

        - `type: optional "api_actor"`

          default: api_actor

        - `api_key_id: string`

        - `ip_address: string`

        - `user_agent: string`

      - `UserActor object`

        - `type: optional "user_actor"`

          default: user_actor

        - `email_address: string`

          format: email

        - `ip_address: string`

        - `user_agent: string`

        - `user_id: string`

      - `UnauthenticatedUserActor object`

        - `type: optional "unauthenticated_user_actor"`

          default: unauthenticated_user_actor

        - `ip_address: string`

        - `user_agent: string`

        - `unauthenticated_email_address: optional string or null`

          format: email

      - `AnthropicActor object`

        - `type: optional "anthropic_actor"`

          default: anthropic_actor

        - `email_address: optional string or null`

          format: email

      - `SystemActor object`

        Automated background processing performed by Anthropic systems, acting
        without a user or customer credential.

        - `type: optional "system_actor"`

          default: system_actor

        - `service: optional string or null`

          Name of the automated process that performed the action, when known.

      - `AgentActor object`

        An agent acting under its own identity rather than a user's.

        - `type: optional "agent_actor"`

          default: agent_actor

        - `agent_id: string`

          The agent's ID, such as "cagt_01HX...".

      - `AdminAPIKeyActor object`

        - `type: optional "admin_api_key_actor"`

          default: admin_api_key_actor

        - `admin_api_key_id: string`

        - `ip_address: string`

        - `user_agent: string`

      - `ServiceAccountActor object`

        - `type: optional "service_account_actor"`

          default: service_account_actor

        - `ip_address: string`

        - `service_account_id: string`

        - `user_agent: string`

      - `ScimDirectorySyncActor object`

        - `type: optional "scim_directory_sync_actor"`

          default: scim_directory_sync_actor

        - `directory_id: string`

        - `workos_event_id: string`

        - `idp_connection_type: optional string or null`

      - `FederatedIdentityActor object`

        A federated external workload authenticated via a verified OIDC token.

        Carries the verified issuer, subject, and audience claims from the
        presented JWT.

        - `type: optional "federated_identity_actor"`

          default: federated_identity_actor

        - `issuer: string`

        - `subject: string`

        - `audience: optional array of string`

        - `ip_address: optional string or null`

        - `user_agent: optional string or null`

      - `FederatedActor object`

        An external identity asserted by a trusted provider — a cloud-provider
        gateway or a customer-registered federation issuer — acting without an
        Anthropic-provisioned account or service account.

        - `type: optional "federated_actor"`

          default: federated_actor

        - `provider: Aws or Azure or Gcp or Oidc`

          - `Aws object`

            Asserting party: the AWS account the organization is bound to.

            - `type: optional "aws"`

              default: aws

            - `account_id: string`

            - `signed_principal: string`

              The AWS-signed ARN of the IAM principal that requested the token.

          - `Azure object`

            Asserting party: the Azure subscription the organization is bound to.

            - `type: optional "azure"`

              default: azure

            - `subscription_id: string`

          - `Gcp object`

            Asserting party: the GCP project the organization is bound to.

            - `type: optional "gcp"`

              default: gcp

            - `project_number: string`

          - `Oidc object`

            Asserting party: a customer-registered OIDC federation issuer.

            - `type: optional "oidc"`

              default: oidc

            - `issuer: optional string or null`

              The federation issuer's URL. Null when the presented credential failed verification.

        - `ip_address: optional string or null`

        - `subject: optional string or null`

          The provider's verified identifier for the caller; its form depends on the provider.

        - `user_agent: optional string or null`

      - `AttestedDeviceActor object`

        An attested mobile device authenticated via Apple App Attest.

        - `type: optional "attested_device_actor"`

          default: attested_device_actor

        - `external_client_id: string`

        - `kid_hash: string`

        - `ip_address: optional string or null`

        - `user_agent: optional string or null`

    - `gcp_project_number: string`

      Number of the Google Cloud project whose data controls were updated

    - `id: optional string`

      Unique identifier for the activity e.g. 'activity_abcd1234'

    - `created_at: optional string`

      When this activity occurred.

      format: date-time

    - `organization_id: optional string or null`

      Organization ID this activity is associated with

    - `organization_uuid: optional string or null`

      Organization UUID where the activity occurred. Null when the activity is not tied to an organization (for example, login and logout events or calls to the Compliance API).

    - `updates: optional array of object`

      The changes applied in this update

      - `type: "cmek_external_key_id" or "storage_bucket" or "unspecified"`

        The setting that changed

        - `"cmek_external_key_id"`

          The customer-managed encryption key configured for the region changed. `previous_value` and `current_value` are the IDs of the old and new External Keys.

        - `"storage_bucket"`

          The Cloud Storage bucket configured for the region changed. `previous_value` and `current_value` are the numbers of the Google Cloud projects that hold the old and new buckets, and are equal when both buckets are in one project.

        - `"unspecified"`

          Not used. No activity is recorded with this value.

      - `region: string`

        Region code the setting applies to, for example `us`

      - `current_value: optional string or null`

        Setting value immediately after this change; absent when the region has no value

      - `previous_value: optional string or null`

        Setting value immediately before this change; absent when the region had no value

  - `PlatformMemoryCreated object`

    An agent memory document was created.

    - `type: optional "platform_memory_created"`

      default: platform_memory_created

    - `actor: APIActor or UserActor or UnauthenticatedUserActor or 9 more`

      - `APIActor object`

        - `type: optional "api_actor"`

          default: api_actor

        - `api_key_id: string`

        - `ip_address: string`

        - `user_agent: string`

      - `UserActor object`

        - `type: optional "user_actor"`

          default: user_actor

        - `email_address: string`

          format: email

        - `ip_address: string`

        - `user_agent: string`

        - `user_id: string`

      - `UnauthenticatedUserActor object`

        - `type: optional "unauthenticated_user_actor"`

          default: unauthenticated_user_actor

        - `ip_address: string`

        - `user_agent: string`

        - `unauthenticated_email_address: optional string or null`

          format: email

      - `AnthropicActor object`

        - `type: optional "anthropic_actor"`

          default: anthropic_actor

        - `email_address: optional string or null`

          format: email

      - `SystemActor object`

        Automated background processing performed by Anthropic systems, acting
        without a user or customer credential.

        - `type: optional "system_actor"`

          default: system_actor

        - `service: optional string or null`

          Name of the automated process that performed the action, when known.

      - `AgentActor object`

        An agent acting under its own identity rather than a user's.

        - `type: optional "agent_actor"`

          default: agent_actor

        - `agent_id: string`

          The agent's ID, such as "cagt_01HX...".

      - `AdminAPIKeyActor object`

        - `type: optional "admin_api_key_actor"`

          default: admin_api_key_actor

        - `admin_api_key_id: string`

        - `ip_address: string`

        - `user_agent: string`

      - `ServiceAccountActor object`

        - `type: optional "service_account_actor"`

          default: service_account_actor

        - `ip_address: string`

        - `service_account_id: string`

        - `user_agent: string`

      - `ScimDirectorySyncActor object`

        - `type: optional "scim_directory_sync_actor"`

          default: scim_directory_sync_actor

        - `directory_id: string`

        - `workos_event_id: string`

        - `idp_connection_type: optional string or null`

      - `FederatedIdentityActor object`

        A federated external workload authenticated via a verified OIDC token.

        Carries the verified issuer, subject, and audience claims from the
        presented JWT.

        - `type: optional "federated_identity_actor"`

          default: federated_identity_actor

        - `issuer: string`

        - `subject: string`

        - `audience: optional array of string`

        - `ip_address: optional string or null`

        - `user_agent: optional string or null`

      - `FederatedActor object`

        An external identity asserted by a trusted provider — a cloud-provider
        gateway or a customer-registered federation issuer — acting without an
        Anthropic-provisioned account or service account.

        - `type: optional "federated_actor"`

          default: federated_actor

        - `provider: Aws or Azure or Gcp or Oidc`

          - `Aws object`

            Asserting party: the AWS account the organization is bound to.

            - `type: optional "aws"`

              default: aws

            - `account_id: string`

            - `signed_principal: string`

              The AWS-signed ARN of the IAM principal that requested the token.

          - `Azure object`

            Asserting party: the Azure subscription the organization is bound to.

            - `type: optional "azure"`

              default: azure

            - `subscription_id: string`

          - `Gcp object`

            Asserting party: the GCP project the organization is bound to.

            - `type: optional "gcp"`

              default: gcp

            - `project_number: string`

          - `Oidc object`

            Asserting party: a customer-registered OIDC federation issuer.

            - `type: optional "oidc"`

              default: oidc

            - `issuer: optional string or null`

              The federation issuer's URL. Null when the presented credential failed verification.

        - `ip_address: optional string or null`

        - `subject: optional string or null`

          The provider's verified identifier for the caller; its form depends on the provider.

        - `user_agent: optional string or null`

      - `AttestedDeviceActor object`

        An attested mobile device authenticated via Apple App Attest.

        - `type: optional "attested_device_actor"`

          default: attested_device_actor

        - `external_client_id: string`

        - `kid_hash: string`

        - `ip_address: optional string or null`

        - `user_agent: optional string or null`

    - `memory_id: string`

      Tagged memory ID, e.g. "mem_01HX...".

    - `memory_store_id: string`

      Tagged ID of the memory store the memory belongs to, e.g. "memstore_01HX...".

    - `id: optional string`

      Unique identifier for the activity e.g. 'activity_abcd1234'

    - `created_at: optional string`

      When this activity occurred.

      format: date-time

    - `memory_version_id: optional string or null`

      Tagged ID of the memory version produced by this change, e.g. "memver_01HX...". Links this event to the version history.

    - `organization_id: optional string or null`

      Organization ID this activity is associated with

    - `organization_uuid: optional string or null`

      Organization UUID where the activity occurred. Null when the activity is not tied to an organization (for example, login and logout events or calls to the Compliance API).

    - `workspace_id: optional string or null`

      Tagged ID of the workspace the request was scoped to, e.g. "wrkspc_01HX...". For organization-scoped credentials this is the organization's default workspace. May differ from the workspace the store was created in when the store is account-scoped.

  - `PlatformMemoryDeleted object`

    An agent memory document was deleted.

    - `type: optional "platform_memory_deleted"`

      default: platform_memory_deleted

    - `actor: APIActor or UserActor or UnauthenticatedUserActor or 9 more`

      - `APIActor object`

        - `type: optional "api_actor"`

          default: api_actor

        - `api_key_id: string`

        - `ip_address: string`

        - `user_agent: string`

      - `UserActor object`

        - `type: optional "user_actor"`

          default: user_actor

        - `email_address: string`

          format: email

        - `ip_address: string`

        - `user_agent: string`

        - `user_id: string`

      - `UnauthenticatedUserActor object`

        - `type: optional "unauthenticated_user_actor"`

          default: unauthenticated_user_actor

        - `ip_address: string`

        - `user_agent: string`

        - `unauthenticated_email_address: optional string or null`

          format: email

      - `AnthropicActor object`

        - `type: optional "anthropic_actor"`

          default: anthropic_actor

        - `email_address: optional string or null`

          format: email

      - `SystemActor object`

        Automated background processing performed by Anthropic systems, acting
        without a user or customer credential.

        - `type: optional "system_actor"`

          default: system_actor

        - `service: optional string or null`

          Name of the automated process that performed the action, when known.

      - `AgentActor object`

        An agent acting under its own identity rather than a user's.

        - `type: optional "agent_actor"`

          default: agent_actor

        - `agent_id: string`

          The agent's ID, such as "cagt_01HX...".

      - `AdminAPIKeyActor object`

        - `type: optional "admin_api_key_actor"`

          default: admin_api_key_actor

        - `admin_api_key_id: string`

        - `ip_address: string`

        - `user_agent: string`

      - `ServiceAccountActor object`

        - `type: optional "service_account_actor"`

          default: service_account_actor

        - `ip_address: string`

        - `service_account_id: string`

        - `user_agent: string`

      - `ScimDirectorySyncActor object`

        - `type: optional "scim_directory_sync_actor"`

          default: scim_directory_sync_actor

        - `directory_id: string`

        - `workos_event_id: string`

        - `idp_connection_type: optional string or null`

      - `FederatedIdentityActor object`

        A federated external workload authenticated via a verified OIDC token.

        Carries the verified issuer, subject, and audience claims from the
        presented JWT.

        - `type: optional "federated_identity_actor"`

          default: federated_identity_actor

        - `issuer: string`

        - `subject: string`

        - `audience: optional array of string`

        - `ip_address: optional string or null`

        - `user_agent: optional string or null`

      - `FederatedActor object`

        An external identity asserted by a trusted provider — a cloud-provider
        gateway or a customer-registered federation issuer — acting without an
        Anthropic-provisioned account or service account.

        - `type: optional "federated_actor"`

          default: federated_actor

        - `provider: Aws or Azure or Gcp or Oidc`

          - `Aws object`

            Asserting party: the AWS account the organization is bound to.

            - `type: optional "aws"`

              default: aws

            - `account_id: string`

            - `signed_principal: string`

              The AWS-signed ARN of the IAM principal that requested the token.

          - `Azure object`

            Asserting party: the Azure subscription the organization is bound to.

            - `type: optional "azure"`

              default: azure

            - `subscription_id: string`

          - `Gcp object`

            Asserting party: the GCP project the organization is bound to.

            - `type: optional "gcp"`

              default: gcp

            - `project_number: string`

          - `Oidc object`

            Asserting party: a customer-registered OIDC federation issuer.

            - `type: optional "oidc"`

              default: oidc

            - `issuer: optional string or null`

              The federation issuer's URL. Null when the presented credential failed verification.

        - `ip_address: optional string or null`

        - `subject: optional string or null`

          The provider's verified identifier for the caller; its form depends on the provider.

        - `user_agent: optional string or null`

      - `AttestedDeviceActor object`

        An attested mobile device authenticated via Apple App Attest.

        - `type: optional "attested_device_actor"`

          default: attested_device_actor

        - `external_client_id: string`

        - `kid_hash: string`

        - `ip_address: optional string or null`

        - `user_agent: optional string or null`

    - `memory_id: string`

      Tagged memory ID, e.g. "mem_01HX...".

    - `memory_store_id: string`

      Tagged ID of the memory store the memory belongs to, e.g. "memstore_01HX...".

    - `id: optional string`

      Unique identifier for the activity e.g. 'activity_abcd1234'

    - `created_at: optional string`

      When this activity occurred.

      format: date-time

    - `memory_version_id: optional string or null`

      Tagged ID of the memory version produced by this change — the deletion tombstone, e.g. "memver_01HX...". Links this event to the version history.

    - `organization_id: optional string or null`

      Organization ID this activity is associated with

    - `organization_uuid: optional string or null`

      Organization UUID where the activity occurred. Null when the activity is not tied to an organization (for example, login and logout events or calls to the Compliance API).

    - `workspace_id: optional string or null`

      Tagged ID of the workspace the request was scoped to, e.g. "wrkspc_01HX...". For organization-scoped credentials this is the organization's default workspace. May differ from the workspace the store was created in when the store is account-scoped.

  - `PlatformMemoryStoreArchived object`

    An agent memory store was archived. Archived stores reject new memory writes and cannot be attached to new sessions; deletion and redaction remain permitted for privacy scrubbing.

    - `type: optional "platform_memory_store_archived"`

      default: platform_memory_store_archived

    - `actor: APIActor or UserActor or UnauthenticatedUserActor or 9 more`

      - `APIActor object`

        - `type: optional "api_actor"`

          default: api_actor

        - `api_key_id: string`

        - `ip_address: string`

        - `user_agent: string`

      - `UserActor object`

        - `type: optional "user_actor"`

          default: user_actor

        - `email_address: string`

          format: email

        - `ip_address: string`

        - `user_agent: string`

        - `user_id: string`

      - `UnauthenticatedUserActor object`

        - `type: optional "unauthenticated_user_actor"`

          default: unauthenticated_user_actor

        - `ip_address: string`

        - `user_agent: string`

        - `unauthenticated_email_address: optional string or null`

          format: email

      - `AnthropicActor object`

        - `type: optional "anthropic_actor"`

          default: anthropic_actor

        - `email_address: optional string or null`

          format: email

      - `SystemActor object`

        Automated background processing performed by Anthropic systems, acting
        without a user or customer credential.

        - `type: optional "system_actor"`

          default: system_actor

        - `service: optional string or null`

          Name of the automated process that performed the action, when known.

      - `AgentActor object`

        An agent acting under its own identity rather than a user's.

        - `type: optional "agent_actor"`

          default: agent_actor

        - `agent_id: string`

          The agent's ID, such as "cagt_01HX...".

      - `AdminAPIKeyActor object`

        - `type: optional "admin_api_key_actor"`

          default: admin_api_key_actor

        - `admin_api_key_id: string`

        - `ip_address: string`

        - `user_agent: string`

      - `ServiceAccountActor object`

        - `type: optional "service_account_actor"`

          default: service_account_actor

        - `ip_address: string`

        - `service_account_id: string`

        - `user_agent: string`

      - `ScimDirectorySyncActor object`

        - `type: optional "scim_directory_sync_actor"`

          default: scim_directory_sync_actor

        - `directory_id: string`

        - `workos_event_id: string`

        - `idp_connection_type: optional string or null`

      - `FederatedIdentityActor object`

        A federated external workload authenticated via a verified OIDC token.

        Carries the verified issuer, subject, and audience claims from the
        presented JWT.

        - `type: optional "federated_identity_actor"`

          default: federated_identity_actor

        - `issuer: string`

        - `subject: string`

        - `audience: optional array of string`

        - `ip_address: optional string or null`

        - `user_agent: optional string or null`

      - `FederatedActor object`

        An external identity asserted by a trusted provider — a cloud-provider
        gateway or a customer-registered federation issuer — acting without an
        Anthropic-provisioned account or service account.

        - `type: optional "federated_actor"`

          default: federated_actor

        - `provider: Aws or Azure or Gcp or Oidc`

          - `Aws object`

            Asserting party: the AWS account the organization is bound to.

            - `type: optional "aws"`

              default: aws

            - `account_id: string`

            - `signed_principal: string`

              The AWS-signed ARN of the IAM principal that requested the token.

          - `Azure object`

            Asserting party: the Azure subscription the organization is bound to.

            - `type: optional "azure"`

              default: azure

            - `subscription_id: string`

          - `Gcp object`

            Asserting party: the GCP project the organization is bound to.

            - `type: optional "gcp"`

              default: gcp

            - `project_number: string`

          - `Oidc object`

            Asserting party: a customer-registered OIDC federation issuer.

            - `type: optional "oidc"`

              default: oidc

            - `issuer: optional string or null`

              The federation issuer's URL. Null when the presented credential failed verification.

        - `ip_address: optional string or null`

        - `subject: optional string or null`

          The provider's verified identifier for the caller; its form depends on the provider.

        - `user_agent: optional string or null`

      - `AttestedDeviceActor object`

        An attested mobile device authenticated via Apple App Attest.

        - `type: optional "attested_device_actor"`

          default: attested_device_actor

        - `external_client_id: string`

        - `kid_hash: string`

        - `ip_address: optional string or null`

        - `user_agent: optional string or null`

    - `memory_store_id: string`

      Tagged memory store ID, e.g. "memstore_01HX...".

    - `id: optional string`

      Unique identifier for the activity e.g. 'activity_abcd1234'

    - `created_at: optional string`

      When this activity occurred.

      format: date-time

    - `organization_id: optional string or null`

      Organization ID this activity is associated with

    - `organization_uuid: optional string or null`

      Organization UUID where the activity occurred. Null when the activity is not tied to an organization (for example, login and logout events or calls to the Compliance API).

    - `workspace_id: optional string or null`

      Tagged ID of the workspace the request was scoped to, e.g. "wrkspc_01HX...". For organization-scoped credentials this is the organization's default workspace. May differ from the workspace the store was created in when the store is account-scoped.

  - `PlatformMemoryStoreCreated object`

    An agent memory store was created.

    - `type: optional "platform_memory_store_created"`

      default: platform_memory_store_created

    - `actor: APIActor or UserActor or UnauthenticatedUserActor or 9 more`

      - `APIActor object`

        - `type: optional "api_actor"`

          default: api_actor

        - `api_key_id: string`

        - `ip_address: string`

        - `user_agent: string`

      - `UserActor object`

        - `type: optional "user_actor"`

          default: user_actor

        - `email_address: string`

          format: email

        - `ip_address: string`

        - `user_agent: string`

        - `user_id: string`

      - `UnauthenticatedUserActor object`

        - `type: optional "unauthenticated_user_actor"`

          default: unauthenticated_user_actor

        - `ip_address: string`

        - `user_agent: string`

        - `unauthenticated_email_address: optional string or null`

          format: email

      - `AnthropicActor object`

        - `type: optional "anthropic_actor"`

          default: anthropic_actor

        - `email_address: optional string or null`

          format: email

      - `SystemActor object`

        Automated background processing performed by Anthropic systems, acting
        without a user or customer credential.

        - `type: optional "system_actor"`

          default: system_actor

        - `service: optional string or null`

          Name of the automated process that performed the action, when known.

      - `AgentActor object`

        An agent acting under its own identity rather than a user's.

        - `type: optional "agent_actor"`

          default: agent_actor

        - `agent_id: string`

          The agent's ID, such as "cagt_01HX...".

      - `AdminAPIKeyActor object`

        - `type: optional "admin_api_key_actor"`

          default: admin_api_key_actor

        - `admin_api_key_id: string`

        - `ip_address: string`

        - `user_agent: string`

      - `ServiceAccountActor object`

        - `type: optional "service_account_actor"`

          default: service_account_actor

        - `ip_address: string`

        - `service_account_id: string`

        - `user_agent: string`

      - `ScimDirectorySyncActor object`

        - `type: optional "scim_directory_sync_actor"`

          default: scim_directory_sync_actor

        - `directory_id: string`

        - `workos_event_id: string`

        - `idp_connection_type: optional string or null`

      - `FederatedIdentityActor object`

        A federated external workload authenticated via a verified OIDC token.

        Carries the verified issuer, subject, and audience claims from the
        presented JWT.

        - `type: optional "federated_identity_actor"`

          default: federated_identity_actor

        - `issuer: string`

        - `subject: string`

        - `audience: optional array of string`

        - `ip_address: optional string or null`

        - `user_agent: optional string or null`

      - `FederatedActor object`

        An external identity asserted by a trusted provider — a cloud-provider
        gateway or a customer-registered federation issuer — acting without an
        Anthropic-provisioned account or service account.

        - `type: optional "federated_actor"`

          default: federated_actor

        - `provider: Aws or Azure or Gcp or Oidc`

          - `Aws object`

            Asserting party: the AWS account the organization is bound to.

            - `type: optional "aws"`

              default: aws

            - `account_id: string`

            - `signed_principal: string`

              The AWS-signed ARN of the IAM principal that requested the token.

          - `Azure object`

            Asserting party: the Azure subscription the organization is bound to.

            - `type: optional "azure"`

              default: azure

            - `subscription_id: string`

          - `Gcp object`

            Asserting party: the GCP project the organization is bound to.

            - `type: optional "gcp"`

              default: gcp

            - `project_number: string`

          - `Oidc object`

            Asserting party: a customer-registered OIDC federation issuer.

            - `type: optional "oidc"`

              default: oidc

            - `issuer: optional string or null`

              The federation issuer's URL. Null when the presented credential failed verification.

        - `ip_address: optional string or null`

        - `subject: optional string or null`

          The provider's verified identifier for the caller; its form depends on the provider.

        - `user_agent: optional string or null`

      - `AttestedDeviceActor object`

        An attested mobile device authenticated via Apple App Attest.

        - `type: optional "attested_device_actor"`

          default: attested_device_actor

        - `external_client_id: string`

        - `kid_hash: string`

        - `ip_address: optional string or null`

        - `user_agent: optional string or null`

    - `memory_store_id: string`

      Tagged memory store ID, e.g. "memstore_01HX...".

    - `id: optional string`

      Unique identifier for the activity e.g. 'activity_abcd1234'

    - `created_at: optional string`

      When this activity occurred.

      format: date-time

    - `organization_id: optional string or null`

      Organization ID this activity is associated with

    - `organization_uuid: optional string or null`

      Organization UUID where the activity occurred. Null when the activity is not tied to an organization (for example, login and logout events or calls to the Compliance API).

    - `workspace_id: optional string or null`

      Tagged ID of the workspace the request was scoped to, e.g. "wrkspc_01HX...". For organization-scoped credentials this is the organization's default workspace. May differ from the workspace the store was created in when the store is account-scoped.

  - `PlatformMemoryStoreDeleted object`

    An agent memory store was deleted. Memory content removal may complete asynchronously for very large stores.

    - `type: optional "platform_memory_store_deleted"`

      default: platform_memory_store_deleted

    - `actor: APIActor or UserActor or UnauthenticatedUserActor or 9 more`

      - `APIActor object`

        - `type: optional "api_actor"`

          default: api_actor

        - `api_key_id: string`

        - `ip_address: string`

        - `user_agent: string`

      - `UserActor object`

        - `type: optional "user_actor"`

          default: user_actor

        - `email_address: string`

          format: email

        - `ip_address: string`

        - `user_agent: string`

        - `user_id: string`

      - `UnauthenticatedUserActor object`

        - `type: optional "unauthenticated_user_actor"`

          default: unauthenticated_user_actor

        - `ip_address: string`

        - `user_agent: string`

        - `unauthenticated_email_address: optional string or null`

          format: email

      - `AnthropicActor object`

        - `type: optional "anthropic_actor"`

          default: anthropic_actor

        - `email_address: optional string or null`

          format: email

      - `SystemActor object`

        Automated background processing performed by Anthropic systems, acting
        without a user or customer credential.

        - `type: optional "system_actor"`

          default: system_actor

        - `service: optional string or null`

          Name of the automated process that performed the action, when known.

      - `AgentActor object`

        An agent acting under its own identity rather than a user's.

        - `type: optional "agent_actor"`

          default: agent_actor

        - `agent_id: string`

          The agent's ID, such as "cagt_01HX...".

      - `AdminAPIKeyActor object`

        - `type: optional "admin_api_key_actor"`

          default: admin_api_key_actor

        - `admin_api_key_id: string`

        - `ip_address: string`

        - `user_agent: string`

      - `ServiceAccountActor object`

        - `type: optional "service_account_actor"`

          default: service_account_actor

        - `ip_address: string`

        - `service_account_id: string`

        - `user_agent: string`

      - `ScimDirectorySyncActor object`

        - `type: optional "scim_directory_sync_actor"`

          default: scim_directory_sync_actor

        - `directory_id: string`

        - `workos_event_id: string`

        - `idp_connection_type: optional string or null`

      - `FederatedIdentityActor object`

        A federated external workload authenticated via a verified OIDC token.

        Carries the verified issuer, subject, and audience claims from the
        presented JWT.

        - `type: optional "federated_identity_actor"`

          default: federated_identity_actor

        - `issuer: string`

        - `subject: string`

        - `audience: optional array of string`

        - `ip_address: optional string or null`

        - `user_agent: optional string or null`

      - `FederatedActor object`

        An external identity asserted by a trusted provider — a cloud-provider
        gateway or a customer-registered federation issuer — acting without an
        Anthropic-provisioned account or service account.

        - `type: optional "federated_actor"`

          default: federated_actor

        - `provider: Aws or Azure or Gcp or Oidc`

          - `Aws object`

            Asserting party: the AWS account the organization is bound to.

            - `type: optional "aws"`

              default: aws

            - `account_id: string`

            - `signed_principal: string`

              The AWS-signed ARN of the IAM principal that requested the token.

          - `Azure object`

            Asserting party: the Azure subscription the organization is bound to.

            - `type: optional "azure"`

              default: azure

            - `subscription_id: string`

          - `Gcp object`

            Asserting party: the GCP project the organization is bound to.

            - `type: optional "gcp"`

              default: gcp

            - `project_number: string`

          - `Oidc object`

            Asserting party: a customer-registered OIDC federation issuer.

            - `type: optional "oidc"`

              default: oidc

            - `issuer: optional string or null`

              The federation issuer's URL. Null when the presented credential failed verification.

        - `ip_address: optional string or null`

        - `subject: optional string or null`

          The provider's verified identifier for the caller; its form depends on the provider.

        - `user_agent: optional string or null`

      - `AttestedDeviceActor object`

        An attested mobile device authenticated via Apple App Attest.

        - `type: optional "attested_device_actor"`

          default: attested_device_actor

        - `external_client_id: string`

        - `kid_hash: string`

        - `ip_address: optional string or null`

        - `user_agent: optional string or null`

    - `memory_store_id: string`

      Tagged memory store ID, e.g. "memstore_01HX...".

    - `id: optional string`

      Unique identifier for the activity e.g. 'activity_abcd1234'

    - `created_at: optional string`

      When this activity occurred.

      format: date-time

    - `organization_id: optional string or null`

      Organization ID this activity is associated with

    - `organization_uuid: optional string or null`

      Organization UUID where the activity occurred. Null when the activity is not tied to an organization (for example, login and logout events or calls to the Compliance API).

    - `workspace_id: optional string or null`

      Tagged ID of the workspace the request was scoped to, e.g. "wrkspc_01HX...". For organization-scoped credentials this is the organization's default workspace. May differ from the workspace the store was created in when the store is account-scoped.

  - `PlatformMemoryStoreUpdated object`

    An agent memory store's name, description, or metadata was updated.

    - `type: optional "platform_memory_store_updated"`

      default: platform_memory_store_updated

    - `actor: APIActor or UserActor or UnauthenticatedUserActor or 9 more`

      - `APIActor object`

        - `type: optional "api_actor"`

          default: api_actor

        - `api_key_id: string`

        - `ip_address: string`

        - `user_agent: string`

      - `UserActor object`

        - `type: optional "user_actor"`

          default: user_actor

        - `email_address: string`

          format: email

        - `ip_address: string`

        - `user_agent: string`

        - `user_id: string`

      - `UnauthenticatedUserActor object`

        - `type: optional "unauthenticated_user_actor"`

          default: unauthenticated_user_actor

        - `ip_address: string`

        - `user_agent: string`

        - `unauthenticated_email_address: optional string or null`

          format: email

      - `AnthropicActor object`

        - `type: optional "anthropic_actor"`

          default: anthropic_actor

        - `email_address: optional string or null`

          format: email

      - `SystemActor object`

        Automated background processing performed by Anthropic systems, acting
        without a user or customer credential.

        - `type: optional "system_actor"`

          default: system_actor

        - `service: optional string or null`

          Name of the automated process that performed the action, when known.

      - `AgentActor object`

        An agent acting under its own identity rather than a user's.

        - `type: optional "agent_actor"`

          default: agent_actor

        - `agent_id: string`

          The agent's ID, such as "cagt_01HX...".

      - `AdminAPIKeyActor object`

        - `type: optional "admin_api_key_actor"`

          default: admin_api_key_actor

        - `admin_api_key_id: string`

        - `ip_address: string`

        - `user_agent: string`

      - `ServiceAccountActor object`

        - `type: optional "service_account_actor"`

          default: service_account_actor

        - `ip_address: string`

        - `service_account_id: string`

        - `user_agent: string`

      - `ScimDirectorySyncActor object`

        - `type: optional "scim_directory_sync_actor"`

          default: scim_directory_sync_actor

        - `directory_id: string`

        - `workos_event_id: string`

        - `idp_connection_type: optional string or null`

      - `FederatedIdentityActor object`

        A federated external workload authenticated via a verified OIDC token.

        Carries the verified issuer, subject, and audience claims from the
        presented JWT.

        - `type: optional "federated_identity_actor"`

          default: federated_identity_actor

        - `issuer: string`

        - `subject: string`

        - `audience: optional array of string`

        - `ip_address: optional string or null`

        - `user_agent: optional string or null`

      - `FederatedActor object`

        An external identity asserted by a trusted provider — a cloud-provider
        gateway or a customer-registered federation issuer — acting without an
        Anthropic-provisioned account or service account.

        - `type: optional "federated_actor"`

          default: federated_actor

        - `provider: Aws or Azure or Gcp or Oidc`

          - `Aws object`

            Asserting party: the AWS account the organization is bound to.

            - `type: optional "aws"`

              default: aws

            - `account_id: string`

            - `signed_principal: string`

              The AWS-signed ARN of the IAM principal that requested the token.

          - `Azure object`

            Asserting party: the Azure subscription the organization is bound to.

            - `type: optional "azure"`

              default: azure

            - `subscription_id: string`

          - `Gcp object`

            Asserting party: the GCP project the organization is bound to.

            - `type: optional "gcp"`

              default: gcp

            - `project_number: string`

          - `Oidc object`

            Asserting party: a customer-registered OIDC federation issuer.

            - `type: optional "oidc"`

              default: oidc

            - `issuer: optional string or null`

              The federation issuer's URL. Null when the presented credential failed verification.

        - `ip_address: optional string or null`

        - `subject: optional string or null`

          The provider's verified identifier for the caller; its form depends on the provider.

        - `user_agent: optional string or null`

      - `AttestedDeviceActor object`

        An attested mobile device authenticated via Apple App Attest.

        - `type: optional "attested_device_actor"`

          default: attested_device_actor

        - `external_client_id: string`

        - `kid_hash: string`

        - `ip_address: optional string or null`

        - `user_agent: optional string or null`

    - `memory_store_id: string`

      Tagged memory store ID, e.g. "memstore_01HX...".

    - `id: optional string`

      Unique identifier for the activity e.g. 'activity_abcd1234'

    - `created_at: optional string`

      When this activity occurred.

      format: date-time

    - `organization_id: optional string or null`

      Organization ID this activity is associated with

    - `organization_uuid: optional string or null`

      Organization UUID where the activity occurred. Null when the activity is not tied to an organization (for example, login and logout events or calls to the Compliance API).

    - `workspace_id: optional string or null`

      Tagged ID of the workspace the request was scoped to, e.g. "wrkspc_01HX...". For organization-scoped credentials this is the organization's default workspace. May differ from the workspace the store was created in when the store is account-scoped.

  - `PlatformMemoryUpdated object`

    An agent memory document's content or path was updated.

    - `type: optional "platform_memory_updated"`

      default: platform_memory_updated

    - `actor: APIActor or UserActor or UnauthenticatedUserActor or 9 more`

      - `APIActor object`

        - `type: optional "api_actor"`

          default: api_actor

        - `api_key_id: string`

        - `ip_address: string`

        - `user_agent: string`

      - `UserActor object`

        - `type: optional "user_actor"`

          default: user_actor

        - `email_address: string`

          format: email

        - `ip_address: string`

        - `user_agent: string`

        - `user_id: string`

      - `UnauthenticatedUserActor object`

        - `type: optional "unauthenticated_user_actor"`

          default: unauthenticated_user_actor

        - `ip_address: string`

        - `user_agent: string`

        - `unauthenticated_email_address: optional string or null`

          format: email

      - `AnthropicActor object`

        - `type: optional "anthropic_actor"`

          default: anthropic_actor

        - `email_address: optional string or null`

          format: email

      - `SystemActor object`

        Automated background processing performed by Anthropic systems, acting
        without a user or customer credential.

        - `type: optional "system_actor"`

          default: system_actor

        - `service: optional string or null`

          Name of the automated process that performed the action, when known.

      - `AgentActor object`

        An agent acting under its own identity rather than a user's.

        - `type: optional "agent_actor"`

          default: agent_actor

        - `agent_id: string`

          The agent's ID, such as "cagt_01HX...".

      - `AdminAPIKeyActor object`

        - `type: optional "admin_api_key_actor"`

          default: admin_api_key_actor

        - `admin_api_key_id: string`

        - `ip_address: string`

        - `user_agent: string`

      - `ServiceAccountActor object`

        - `type: optional "service_account_actor"`

          default: service_account_actor

        - `ip_address: string`

        - `service_account_id: string`

        - `user_agent: string`

      - `ScimDirectorySyncActor object`

        - `type: optional "scim_directory_sync_actor"`

          default: scim_directory_sync_actor

        - `directory_id: string`

        - `workos_event_id: string`

        - `idp_connection_type: optional string or null`

      - `FederatedIdentityActor object`

        A federated external workload authenticated via a verified OIDC token.

        Carries the verified issuer, subject, and audience claims from the
        presented JWT.

        - `type: optional "federated_identity_actor"`

          default: federated_identity_actor

        - `issuer: string`

        - `subject: string`

        - `audience: optional array of string`

        - `ip_address: optional string or null`

        - `user_agent: optional string or null`

      - `FederatedActor object`

        An external identity asserted by a trusted provider — a cloud-provider
        gateway or a customer-registered federation issuer — acting without an
        Anthropic-provisioned account or service account.

        - `type: optional "federated_actor"`

          default: federated_actor

        - `provider: Aws or Azure or Gcp or Oidc`

          - `Aws object`

            Asserting party: the AWS account the organization is bound to.

            - `type: optional "aws"`

              default: aws

            - `account_id: string`

            - `signed_principal: string`

              The AWS-signed ARN of the IAM principal that requested the token.

          - `Azure object`

            Asserting party: the Azure subscription the organization is bound to.

            - `type: optional "azure"`

              default: azure

            - `subscription_id: string`

          - `Gcp object`

            Asserting party: the GCP project the organization is bound to.

            - `type: optional "gcp"`

              default: gcp

            - `project_number: string`

          - `Oidc object`

            Asserting party: a customer-registered OIDC federation issuer.

            - `type: optional "oidc"`

              default: oidc

            - `issuer: optional string or null`

              The federation issuer's URL. Null when the presented credential failed verification.

        - `ip_address: optional string or null`

        - `subject: optional string or null`

          The provider's verified identifier for the caller; its form depends on the provider.

        - `user_agent: optional string or null`

      - `AttestedDeviceActor object`

        An attested mobile device authenticated via Apple App Attest.

        - `type: optional "attested_device_actor"`

          default: attested_device_actor

        - `external_client_id: string`

        - `kid_hash: string`

        - `ip_address: optional string or null`

        - `user_agent: optional string or null`

    - `memory_id: string`

      Tagged memory ID, e.g. "mem_01HX...".

    - `memory_store_id: string`

      Tagged ID of the memory store the memory belongs to, e.g. "memstore_01HX...".

    - `id: optional string`

      Unique identifier for the activity e.g. 'activity_abcd1234'

    - `created_at: optional string`

      When this activity occurred.

      format: date-time

    - `memory_version_id: optional string or null`

      Tagged ID of the memory version produced by this change, e.g. "memver_01HX...". Links this event to the version history.

    - `organization_id: optional string or null`

      Organization ID this activity is associated with

    - `organization_uuid: optional string or null`

      Organization UUID where the activity occurred. Null when the activity is not tied to an organization (for example, login and logout events or calls to the Compliance API).

    - `workspace_id: optional string or null`

      Tagged ID of the workspace the request was scoped to, e.g. "wrkspc_01HX...". For organization-scoped credentials this is the organization's default workspace. May differ from the workspace the store was created in when the store is account-scoped.

  - `PlatformMemoryVersionRedacted object`

    A historical version of an agent memory document was redacted. Redaction scrubs the stored content of a specific version while preserving the version's existence in the history.

    - `type: optional "platform_memory_version_redacted"`

      default: platform_memory_version_redacted

    - `actor: APIActor or UserActor or UnauthenticatedUserActor or 9 more`

      - `APIActor object`

        - `type: optional "api_actor"`

          default: api_actor

        - `api_key_id: string`

        - `ip_address: string`

        - `user_agent: string`

      - `UserActor object`

        - `type: optional "user_actor"`

          default: user_actor

        - `email_address: string`

          format: email

        - `ip_address: string`

        - `user_agent: string`

        - `user_id: string`

      - `UnauthenticatedUserActor object`

        - `type: optional "unauthenticated_user_actor"`

          default: unauthenticated_user_actor

        - `ip_address: string`

        - `user_agent: string`

        - `unauthenticated_email_address: optional string or null`

          format: email

      - `AnthropicActor object`

        - `type: optional "anthropic_actor"`

          default: anthropic_actor

        - `email_address: optional string or null`

          format: email

      - `SystemActor object`

        Automated background processing performed by Anthropic systems, acting
        without a user or customer credential.

        - `type: optional "system_actor"`

          default: system_actor

        - `service: optional string or null`

          Name of the automated process that performed the action, when known.

      - `AgentActor object`

        An agent acting under its own identity rather than a user's.

        - `type: optional "agent_actor"`

          default: agent_actor

        - `agent_id: string`

          The agent's ID, such as "cagt_01HX...".

      - `AdminAPIKeyActor object`

        - `type: optional "admin_api_key_actor"`

          default: admin_api_key_actor

        - `admin_api_key_id: string`

        - `ip_address: string`

        - `user_agent: string`

      - `ServiceAccountActor object`

        - `type: optional "service_account_actor"`

          default: service_account_actor

        - `ip_address: string`

        - `service_account_id: string`

        - `user_agent: string`

      - `ScimDirectorySyncActor object`

        - `type: optional "scim_directory_sync_actor"`

          default: scim_directory_sync_actor

        - `directory_id: string`

        - `workos_event_id: string`

        - `idp_connection_type: optional string or null`

      - `FederatedIdentityActor object`

        A federated external workload authenticated via a verified OIDC token.

        Carries the verified issuer, subject, and audience claims from the
        presented JWT.

        - `type: optional "federated_identity_actor"`

          default: federated_identity_actor

        - `issuer: string`

        - `subject: string`

        - `audience: optional array of string`

        - `ip_address: optional string or null`

        - `user_agent: optional string or null`

      - `FederatedActor object`

        An external identity asserted by a trusted provider — a cloud-provider
        gateway or a customer-registered federation issuer — acting without an
        Anthropic-provisioned account or service account.

        - `type: optional "federated_actor"`

          default: federated_actor

        - `provider: Aws or Azure or Gcp or Oidc`

          - `Aws object`

            Asserting party: the AWS account the organization is bound to.

            - `type: optional "aws"`

              default: aws

            - `account_id: string`

            - `signed_principal: string`

              The AWS-signed ARN of the IAM principal that requested the token.

          - `Azure object`

            Asserting party: the Azure subscription the organization is bound to.

            - `type: optional "azure"`

              default: azure

            - `subscription_id: string`

          - `Gcp object`

            Asserting party: the GCP project the organization is bound to.

            - `type: optional "gcp"`

              default: gcp

            - `project_number: string`

          - `Oidc object`

            Asserting party: a customer-registered OIDC federation issuer.

            - `type: optional "oidc"`

              default: oidc

            - `issuer: optional string or null`

              The federation issuer's URL. Null when the presented credential failed verification.

        - `ip_address: optional string or null`

        - `subject: optional string or null`

          The provider's verified identifier for the caller; its form depends on the provider.

        - `user_agent: optional string or null`

      - `AttestedDeviceActor object`

        An attested mobile device authenticated via Apple App Attest.

        - `type: optional "attested_device_actor"`

          default: attested_device_actor

        - `external_client_id: string`

        - `kid_hash: string`

        - `ip_address: optional string or null`

        - `user_agent: optional string or null`

    - `memory_id: string`

      Tagged ID of the memory the version belongs to, e.g. "mem_01HX...".

    - `memory_store_id: string`

      Tagged ID of the memory store the memory belongs to, e.g. "memstore_01HX...".

    - `memory_version_id: string`

      Tagged memory version ID, e.g. "memver_01HX...".

    - `id: optional string`

      Unique identifier for the activity e.g. 'activity_abcd1234'

    - `created_at: optional string`

      When this activity occurred.

      format: date-time

    - `organization_id: optional string or null`

      Organization ID this activity is associated with

    - `organization_uuid: optional string or null`

      Organization UUID where the activity occurred. Null when the activity is not tied to an organization (for example, login and logout events or calls to the Compliance API).

    - `workspace_id: optional string or null`

      Tagged ID of the workspace the request was scoped to, e.g. "wrkspc_01HX...". For organization-scoped credentials this is the organization's default workspace. May differ from the workspace the store was created in when the store is account-scoped.

  - `PlatformMessageBatchDeleted object`

    A Message Batch, with its results, was deleted via DELETE /v1/messages/batches/{message_batch_id}.

    - `type: optional "platform_message_batch_deleted"`

      default: platform_message_batch_deleted

    - `actor: APIActor or UserActor or UnauthenticatedUserActor or 9 more`

      - `APIActor object`

        - `type: optional "api_actor"`

          default: api_actor

        - `api_key_id: string`

        - `ip_address: string`

        - `user_agent: string`

      - `UserActor object`

        - `type: optional "user_actor"`

          default: user_actor

        - `email_address: string`

          format: email

        - `ip_address: string`

        - `user_agent: string`

        - `user_id: string`

      - `UnauthenticatedUserActor object`

        - `type: optional "unauthenticated_user_actor"`

          default: unauthenticated_user_actor

        - `ip_address: string`

        - `user_agent: string`

        - `unauthenticated_email_address: optional string or null`

          format: email

      - `AnthropicActor object`

        - `type: optional "anthropic_actor"`

          default: anthropic_actor

        - `email_address: optional string or null`

          format: email

      - `SystemActor object`

        Automated background processing performed by Anthropic systems, acting
        without a user or customer credential.

        - `type: optional "system_actor"`

          default: system_actor

        - `service: optional string or null`

          Name of the automated process that performed the action, when known.

      - `AgentActor object`

        An agent acting under its own identity rather than a user's.

        - `type: optional "agent_actor"`

          default: agent_actor

        - `agent_id: string`

          The agent's ID, such as "cagt_01HX...".

      - `AdminAPIKeyActor object`

        - `type: optional "admin_api_key_actor"`

          default: admin_api_key_actor

        - `admin_api_key_id: string`

        - `ip_address: string`

        - `user_agent: string`

      - `ServiceAccountActor object`

        - `type: optional "service_account_actor"`

          default: service_account_actor

        - `ip_address: string`

        - `service_account_id: string`

        - `user_agent: string`

      - `ScimDirectorySyncActor object`

        - `type: optional "scim_directory_sync_actor"`

          default: scim_directory_sync_actor

        - `directory_id: string`

        - `workos_event_id: string`

        - `idp_connection_type: optional string or null`

      - `FederatedIdentityActor object`

        A federated external workload authenticated via a verified OIDC token.

        Carries the verified issuer, subject, and audience claims from the
        presented JWT.

        - `type: optional "federated_identity_actor"`

          default: federated_identity_actor

        - `issuer: string`

        - `subject: string`

        - `audience: optional array of string`

        - `ip_address: optional string or null`

        - `user_agent: optional string or null`

      - `FederatedActor object`

        An external identity asserted by a trusted provider — a cloud-provider
        gateway or a customer-registered federation issuer — acting without an
        Anthropic-provisioned account or service account.

        - `type: optional "federated_actor"`

          default: federated_actor

        - `provider: Aws or Azure or Gcp or Oidc`

          - `Aws object`

            Asserting party: the AWS account the organization is bound to.

            - `type: optional "aws"`

              default: aws

            - `account_id: string`

            - `signed_principal: string`

              The AWS-signed ARN of the IAM principal that requested the token.

          - `Azure object`

            Asserting party: the Azure subscription the organization is bound to.

            - `type: optional "azure"`

              default: azure

            - `subscription_id: string`

          - `Gcp object`

            Asserting party: the GCP project the organization is bound to.

            - `type: optional "gcp"`

              default: gcp

            - `project_number: string`

          - `Oidc object`

            Asserting party: a customer-registered OIDC federation issuer.

            - `type: optional "oidc"`

              default: oidc

            - `issuer: optional string or null`

              The federation issuer's URL. Null when the presented credential failed verification.

        - `ip_address: optional string or null`

        - `subject: optional string or null`

          The provider's verified identifier for the caller; its form depends on the provider.

        - `user_agent: optional string or null`

      - `AttestedDeviceActor object`

        An attested mobile device authenticated via Apple App Attest.

        - `type: optional "attested_device_actor"`

          default: attested_device_actor

        - `external_client_id: string`

        - `kid_hash: string`

        - `ip_address: optional string or null`

        - `user_agent: optional string or null`

    - `message_batch_id: string`

      The ID of the deleted Message Batch, e.g. "msgbatch_01HX...".

    - `id: optional string`

      Unique identifier for the activity e.g. 'activity_abcd1234'

    - `created_at: optional string`

      When this activity occurred.

      format: date-time

    - `organization_id: optional string or null`

      Organization ID this activity is associated with

    - `organization_uuid: optional string or null`

      Organization UUID where the activity occurred. Null when the activity is not tied to an organization (for example, login and logout events or calls to the Compliance API).

  - `PlatformOAuthAppClientSecretCreated object`

    A client secret was created for an OAuth app, so the app can authenticate with it.

    - `type: optional "platform_oauth_app_client_secret_created"`

      default: platform_oauth_app_client_secret_created

    - `actor: APIActor or UserActor or UnauthenticatedUserActor or 9 more`

      - `APIActor object`

        - `type: optional "api_actor"`

          default: api_actor

        - `api_key_id: string`

        - `ip_address: string`

        - `user_agent: string`

      - `UserActor object`

        - `type: optional "user_actor"`

          default: user_actor

        - `email_address: string`

          format: email

        - `ip_address: string`

        - `user_agent: string`

        - `user_id: string`

      - `UnauthenticatedUserActor object`

        - `type: optional "unauthenticated_user_actor"`

          default: unauthenticated_user_actor

        - `ip_address: string`

        - `user_agent: string`

        - `unauthenticated_email_address: optional string or null`

          format: email

      - `AnthropicActor object`

        - `type: optional "anthropic_actor"`

          default: anthropic_actor

        - `email_address: optional string or null`

          format: email

      - `SystemActor object`

        Automated background processing performed by Anthropic systems, acting
        without a user or customer credential.

        - `type: optional "system_actor"`

          default: system_actor

        - `service: optional string or null`

          Name of the automated process that performed the action, when known.

      - `AgentActor object`

        An agent acting under its own identity rather than a user's.

        - `type: optional "agent_actor"`

          default: agent_actor

        - `agent_id: string`

          The agent's ID, such as "cagt_01HX...".

      - `AdminAPIKeyActor object`

        - `type: optional "admin_api_key_actor"`

          default: admin_api_key_actor

        - `admin_api_key_id: string`

        - `ip_address: string`

        - `user_agent: string`

      - `ServiceAccountActor object`

        - `type: optional "service_account_actor"`

          default: service_account_actor

        - `ip_address: string`

        - `service_account_id: string`

        - `user_agent: string`

      - `ScimDirectorySyncActor object`

        - `type: optional "scim_directory_sync_actor"`

          default: scim_directory_sync_actor

        - `directory_id: string`

        - `workos_event_id: string`

        - `idp_connection_type: optional string or null`

      - `FederatedIdentityActor object`

        A federated external workload authenticated via a verified OIDC token.

        Carries the verified issuer, subject, and audience claims from the
        presented JWT.

        - `type: optional "federated_identity_actor"`

          default: federated_identity_actor

        - `issuer: string`

        - `subject: string`

        - `audience: optional array of string`

        - `ip_address: optional string or null`

        - `user_agent: optional string or null`

      - `FederatedActor object`

        An external identity asserted by a trusted provider — a cloud-provider
        gateway or a customer-registered federation issuer — acting without an
        Anthropic-provisioned account or service account.

        - `type: optional "federated_actor"`

          default: federated_actor

        - `provider: Aws or Azure or Gcp or Oidc`

          - `Aws object`

            Asserting party: the AWS account the organization is bound to.

            - `type: optional "aws"`

              default: aws

            - `account_id: string`

            - `signed_principal: string`

              The AWS-signed ARN of the IAM principal that requested the token.

          - `Azure object`

            Asserting party: the Azure subscription the organization is bound to.

            - `type: optional "azure"`

              default: azure

            - `subscription_id: string`

          - `Gcp object`

            Asserting party: the GCP project the organization is bound to.

            - `type: optional "gcp"`

              default: gcp

            - `project_number: string`

          - `Oidc object`

            Asserting party: a customer-registered OIDC federation issuer.

            - `type: optional "oidc"`

              default: oidc

            - `issuer: optional string or null`

              The federation issuer's URL. Null when the presented credential failed verification.

        - `ip_address: optional string or null`

        - `subject: optional string or null`

          The provider's verified identifier for the caller; its form depends on the provider.

        - `user_agent: optional string or null`

      - `AttestedDeviceActor object`

        An attested mobile device authenticated via Apple App Attest.

        - `type: optional "attested_device_actor"`

          default: attested_device_actor

        - `external_client_id: string`

        - `kid_hash: string`

        - `ip_address: optional string or null`

        - `user_agent: optional string or null`

    - `oauth_app_id: string`

      Tagged ID of the OAuth app the secret belongs to

    - `oauth_client_secret_id: string`

      Tagged ID of the new client secret. It identifies the secret and is not the secret.

    - `id: optional string`

      Unique identifier for the activity e.g. 'activity_abcd1234'

    - `created_at: optional string`

      When this activity occurred.

      format: date-time

    - `organization_id: optional string or null`

      Organization ID this activity is associated with

    - `organization_uuid: optional string or null`

      Organization UUID where the activity occurred. Null when the activity is not tied to an organization (for example, login and logout events or calls to the Compliance API).

  - `PlatformOAuthAppClientSecretRevoked object`

    A client secret of an OAuth app was revoked, so the app can no longer authenticate with it.

    - `type: optional "platform_oauth_app_client_secret_revoked"`

      default: platform_oauth_app_client_secret_revoked

    - `actor: APIActor or UserActor or UnauthenticatedUserActor or 9 more`

      - `APIActor object`

        - `type: optional "api_actor"`

          default: api_actor

        - `api_key_id: string`

        - `ip_address: string`

        - `user_agent: string`

      - `UserActor object`

        - `type: optional "user_actor"`

          default: user_actor

        - `email_address: string`

          format: email

        - `ip_address: string`

        - `user_agent: string`

        - `user_id: string`

      - `UnauthenticatedUserActor object`

        - `type: optional "unauthenticated_user_actor"`

          default: unauthenticated_user_actor

        - `ip_address: string`

        - `user_agent: string`

        - `unauthenticated_email_address: optional string or null`

          format: email

      - `AnthropicActor object`

        - `type: optional "anthropic_actor"`

          default: anthropic_actor

        - `email_address: optional string or null`

          format: email

      - `SystemActor object`

        Automated background processing performed by Anthropic systems, acting
        without a user or customer credential.

        - `type: optional "system_actor"`

          default: system_actor

        - `service: optional string or null`

          Name of the automated process that performed the action, when known.

      - `AgentActor object`

        An agent acting under its own identity rather than a user's.

        - `type: optional "agent_actor"`

          default: agent_actor

        - `agent_id: string`

          The agent's ID, such as "cagt_01HX...".

      - `AdminAPIKeyActor object`

        - `type: optional "admin_api_key_actor"`

          default: admin_api_key_actor

        - `admin_api_key_id: string`

        - `ip_address: string`

        - `user_agent: string`

      - `ServiceAccountActor object`

        - `type: optional "service_account_actor"`

          default: service_account_actor

        - `ip_address: string`

        - `service_account_id: string`

        - `user_agent: string`

      - `ScimDirectorySyncActor object`

        - `type: optional "scim_directory_sync_actor"`

          default: scim_directory_sync_actor

        - `directory_id: string`

        - `workos_event_id: string`

        - `idp_connection_type: optional string or null`

      - `FederatedIdentityActor object`

        A federated external workload authenticated via a verified OIDC token.

        Carries the verified issuer, subject, and audience claims from the
        presented JWT.

        - `type: optional "federated_identity_actor"`

          default: federated_identity_actor

        - `issuer: string`

        - `subject: string`

        - `audience: optional array of string`

        - `ip_address: optional string or null`

        - `user_agent: optional string or null`

      - `FederatedActor object`

        An external identity asserted by a trusted provider — a cloud-provider
        gateway or a customer-registered federation issuer — acting without an
        Anthropic-provisioned account or service account.

        - `type: optional "federated_actor"`

          default: federated_actor

        - `provider: Aws or Azure or Gcp or Oidc`

          - `Aws object`

            Asserting party: the AWS account the organization is bound to.

            - `type: optional "aws"`

              default: aws

            - `account_id: string`

            - `signed_principal: string`

              The AWS-signed ARN of the IAM principal that requested the token.

          - `Azure object`

            Asserting party: the Azure subscription the organization is bound to.

            - `type: optional "azure"`

              default: azure

            - `subscription_id: string`

          - `Gcp object`

            Asserting party: the GCP project the organization is bound to.

            - `type: optional "gcp"`

              default: gcp

            - `project_number: string`

          - `Oidc object`

            Asserting party: a customer-registered OIDC federation issuer.

            - `type: optional "oidc"`

              default: oidc

            - `issuer: optional string or null`

              The federation issuer's URL. Null when the presented credential failed verification.

        - `ip_address: optional string or null`

        - `subject: optional string or null`

          The provider's verified identifier for the caller; its form depends on the provider.

        - `user_agent: optional string or null`

      - `AttestedDeviceActor object`

        An attested mobile device authenticated via Apple App Attest.

        - `type: optional "attested_device_actor"`

          default: attested_device_actor

        - `external_client_id: string`

        - `kid_hash: string`

        - `ip_address: optional string or null`

        - `user_agent: optional string or null`

    - `oauth_app_id: string`

      Tagged ID of the OAuth app the secret belonged to

    - `oauth_client_secret_id: string`

      Tagged ID of the revoked client secret. It identifies the secret and is not the secret.

    - `id: optional string`

      Unique identifier for the activity e.g. 'activity_abcd1234'

    - `created_at: optional string`

      When this activity occurred.

      format: date-time

    - `organization_id: optional string or null`

      Organization ID this activity is associated with

    - `organization_uuid: optional string or null`

      Organization UUID where the activity occurred. Null when the activity is not tied to an organization (for example, login and logout events or calls to the Compliance API).

  - `PlatformOAuthAppCreated object`

    An OAuth app was created.

    - `type: optional "platform_oauth_app_created"`

      default: platform_oauth_app_created

    - `actor: APIActor or UserActor or UnauthenticatedUserActor or 9 more`

      - `APIActor object`

        - `type: optional "api_actor"`

          default: api_actor

        - `api_key_id: string`

        - `ip_address: string`

        - `user_agent: string`

      - `UserActor object`

        - `type: optional "user_actor"`

          default: user_actor

        - `email_address: string`

          format: email

        - `ip_address: string`

        - `user_agent: string`

        - `user_id: string`

      - `UnauthenticatedUserActor object`

        - `type: optional "unauthenticated_user_actor"`

          default: unauthenticated_user_actor

        - `ip_address: string`

        - `user_agent: string`

        - `unauthenticated_email_address: optional string or null`

          format: email

      - `AnthropicActor object`

        - `type: optional "anthropic_actor"`

          default: anthropic_actor

        - `email_address: optional string or null`

          format: email

      - `SystemActor object`

        Automated background processing performed by Anthropic systems, acting
        without a user or customer credential.

        - `type: optional "system_actor"`

          default: system_actor

        - `service: optional string or null`

          Name of the automated process that performed the action, when known.

      - `AgentActor object`

        An agent acting under its own identity rather than a user's.

        - `type: optional "agent_actor"`

          default: agent_actor

        - `agent_id: string`

          The agent's ID, such as "cagt_01HX...".

      - `AdminAPIKeyActor object`

        - `type: optional "admin_api_key_actor"`

          default: admin_api_key_actor

        - `admin_api_key_id: string`

        - `ip_address: string`

        - `user_agent: string`

      - `ServiceAccountActor object`

        - `type: optional "service_account_actor"`

          default: service_account_actor

        - `ip_address: string`

        - `service_account_id: string`

        - `user_agent: string`

      - `ScimDirectorySyncActor object`

        - `type: optional "scim_directory_sync_actor"`

          default: scim_directory_sync_actor

        - `directory_id: string`

        - `workos_event_id: string`

        - `idp_connection_type: optional string or null`

      - `FederatedIdentityActor object`

        A federated external workload authenticated via a verified OIDC token.

        Carries the verified issuer, subject, and audience claims from the
        presented JWT.

        - `type: optional "federated_identity_actor"`

          default: federated_identity_actor

        - `issuer: string`

        - `subject: string`

        - `audience: optional array of string`

        - `ip_address: optional string or null`

        - `user_agent: optional string or null`

      - `FederatedActor object`

        An external identity asserted by a trusted provider — a cloud-provider
        gateway or a customer-registered federation issuer — acting without an
        Anthropic-provisioned account or service account.

        - `type: optional "federated_actor"`

          default: federated_actor

        - `provider: Aws or Azure or Gcp or Oidc`

          - `Aws object`

            Asserting party: the AWS account the organization is bound to.

            - `type: optional "aws"`

              default: aws

            - `account_id: string`

            - `signed_principal: string`

              The AWS-signed ARN of the IAM principal that requested the token.

          - `Azure object`

            Asserting party: the Azure subscription the organization is bound to.

            - `type: optional "azure"`

              default: azure

            - `subscription_id: string`

          - `Gcp object`

            Asserting party: the GCP project the organization is bound to.

            - `type: optional "gcp"`

              default: gcp

            - `project_number: string`

          - `Oidc object`

            Asserting party: a customer-registered OIDC federation issuer.

            - `type: optional "oidc"`

              default: oidc

            - `issuer: optional string or null`

              The federation issuer's URL. Null when the presented credential failed verification.

        - `ip_address: optional string or null`

        - `subject: optional string or null`

          The provider's verified identifier for the caller; its form depends on the provider.

        - `user_agent: optional string or null`

      - `AttestedDeviceActor object`

        An attested mobile device authenticated via Apple App Attest.

        - `type: optional "attested_device_actor"`

          default: attested_device_actor

        - `external_client_id: string`

        - `kid_hash: string`

        - `ip_address: optional string or null`

        - `user_agent: optional string or null`

    - `oauth_app_id: string`

      Tagged ID of the created app

    - `id: optional string`

      Unique identifier for the activity e.g. 'activity_abcd1234'

    - `created_at: optional string`

      When this activity occurred.

      format: date-time

    - `operator_service_account_id: optional string or null`

      Tagged ID of the app's operator service account, which the app's back end authenticates as when it calls the Claude API. Null or absent if none was set when the app was created, and for an app that uses Apple App Attest.

    - `organization_id: optional string or null`

      Organization ID this activity is associated with

    - `organization_uuid: optional string or null`

      Organization UUID where the activity occurred. Null when the activity is not tied to an organization (for example, login and logout events or calls to the Compliance API).

    - `redirect_uris: optional array of string`

      URIs that users may be sent back to after they authorize the app. Empty for an app that uses Apple App Attest.

    - `workspace_id: optional string or null`

      Tagged ID of the workspace the app is scoped to. Null or absent if the app is not scoped to a workspace.

  - `PlatformOAuthAppRevoked object`

    An OAuth app was revoked.

    - `type: optional "platform_oauth_app_revoked"`

      default: platform_oauth_app_revoked

    - `actor: APIActor or UserActor or UnauthenticatedUserActor or 9 more`

      - `APIActor object`

        - `type: optional "api_actor"`

          default: api_actor

        - `api_key_id: string`

        - `ip_address: string`

        - `user_agent: string`

      - `UserActor object`

        - `type: optional "user_actor"`

          default: user_actor

        - `email_address: string`

          format: email

        - `ip_address: string`

        - `user_agent: string`

        - `user_id: string`

      - `UnauthenticatedUserActor object`

        - `type: optional "unauthenticated_user_actor"`

          default: unauthenticated_user_actor

        - `ip_address: string`

        - `user_agent: string`

        - `unauthenticated_email_address: optional string or null`

          format: email

      - `AnthropicActor object`

        - `type: optional "anthropic_actor"`

          default: anthropic_actor

        - `email_address: optional string or null`

          format: email

      - `SystemActor object`

        Automated background processing performed by Anthropic systems, acting
        without a user or customer credential.

        - `type: optional "system_actor"`

          default: system_actor

        - `service: optional string or null`

          Name of the automated process that performed the action, when known.

      - `AgentActor object`

        An agent acting under its own identity rather than a user's.

        - `type: optional "agent_actor"`

          default: agent_actor

        - `agent_id: string`

          The agent's ID, such as "cagt_01HX...".

      - `AdminAPIKeyActor object`

        - `type: optional "admin_api_key_actor"`

          default: admin_api_key_actor

        - `admin_api_key_id: string`

        - `ip_address: string`

        - `user_agent: string`

      - `ServiceAccountActor object`

        - `type: optional "service_account_actor"`

          default: service_account_actor

        - `ip_address: string`

        - `service_account_id: string`

        - `user_agent: string`

      - `ScimDirectorySyncActor object`

        - `type: optional "scim_directory_sync_actor"`

          default: scim_directory_sync_actor

        - `directory_id: string`

        - `workos_event_id: string`

        - `idp_connection_type: optional string or null`

      - `FederatedIdentityActor object`

        A federated external workload authenticated via a verified OIDC token.

        Carries the verified issuer, subject, and audience claims from the
        presented JWT.

        - `type: optional "federated_identity_actor"`

          default: federated_identity_actor

        - `issuer: string`

        - `subject: string`

        - `audience: optional array of string`

        - `ip_address: optional string or null`

        - `user_agent: optional string or null`

      - `FederatedActor object`

        An external identity asserted by a trusted provider — a cloud-provider
        gateway or a customer-registered federation issuer — acting without an
        Anthropic-provisioned account or service account.

        - `type: optional "federated_actor"`

          default: federated_actor

        - `provider: Aws or Azure or Gcp or Oidc`

          - `Aws object`

            Asserting party: the AWS account the organization is bound to.

            - `type: optional "aws"`

              default: aws

            - `account_id: string`

            - `signed_principal: string`

              The AWS-signed ARN of the IAM principal that requested the token.

          - `Azure object`

            Asserting party: the Azure subscription the organization is bound to.

            - `type: optional "azure"`

              default: azure

            - `subscription_id: string`

          - `Gcp object`

            Asserting party: the GCP project the organization is bound to.

            - `type: optional "gcp"`

              default: gcp

            - `project_number: string`

          - `Oidc object`

            Asserting party: a customer-registered OIDC federation issuer.

            - `type: optional "oidc"`

              default: oidc

            - `issuer: optional string or null`

              The federation issuer's URL. Null when the presented credential failed verification.

        - `ip_address: optional string or null`

        - `subject: optional string or null`

          The provider's verified identifier for the caller; its form depends on the provider.

        - `user_agent: optional string or null`

      - `AttestedDeviceActor object`

        An attested mobile device authenticated via Apple App Attest.

        - `type: optional "attested_device_actor"`

          default: attested_device_actor

        - `external_client_id: string`

        - `kid_hash: string`

        - `ip_address: optional string or null`

        - `user_agent: optional string or null`

    - `oauth_app_id: string`

      Tagged ID of the revoked app

    - `id: optional string`

      Unique identifier for the activity e.g. 'activity_abcd1234'

    - `created_at: optional string`

      When this activity occurred.

      format: date-time

    - `organization_id: optional string or null`

      Organization ID this activity is associated with

    - `organization_uuid: optional string or null`

      Organization UUID where the activity occurred. Null when the activity is not tied to an organization (for example, login and logout events or calls to the Compliance API).

  - `PlatformOAuthAppUpdated object`

    An OAuth app was updated.

    - `type: optional "platform_oauth_app_updated"`

      default: platform_oauth_app_updated

    - `actor: APIActor or UserActor or UnauthenticatedUserActor or 9 more`

      - `APIActor object`

        - `type: optional "api_actor"`

          default: api_actor

        - `api_key_id: string`

        - `ip_address: string`

        - `user_agent: string`

      - `UserActor object`

        - `type: optional "user_actor"`

          default: user_actor

        - `email_address: string`

          format: email

        - `ip_address: string`

        - `user_agent: string`

        - `user_id: string`

      - `UnauthenticatedUserActor object`

        - `type: optional "unauthenticated_user_actor"`

          default: unauthenticated_user_actor

        - `ip_address: string`

        - `user_agent: string`

        - `unauthenticated_email_address: optional string or null`

          format: email

      - `AnthropicActor object`

        - `type: optional "anthropic_actor"`

          default: anthropic_actor

        - `email_address: optional string or null`

          format: email

      - `SystemActor object`

        Automated background processing performed by Anthropic systems, acting
        without a user or customer credential.

        - `type: optional "system_actor"`

          default: system_actor

        - `service: optional string or null`

          Name of the automated process that performed the action, when known.

      - `AgentActor object`

        An agent acting under its own identity rather than a user's.

        - `type: optional "agent_actor"`

          default: agent_actor

        - `agent_id: string`

          The agent's ID, such as "cagt_01HX...".

      - `AdminAPIKeyActor object`

        - `type: optional "admin_api_key_actor"`

          default: admin_api_key_actor

        - `admin_api_key_id: string`

        - `ip_address: string`

        - `user_agent: string`

      - `ServiceAccountActor object`

        - `type: optional "service_account_actor"`

          default: service_account_actor

        - `ip_address: string`

        - `service_account_id: string`

        - `user_agent: string`

      - `ScimDirectorySyncActor object`

        - `type: optional "scim_directory_sync_actor"`

          default: scim_directory_sync_actor

        - `directory_id: string`

        - `workos_event_id: string`

        - `idp_connection_type: optional string or null`

      - `FederatedIdentityActor object`

        A federated external workload authenticated via a verified OIDC token.

        Carries the verified issuer, subject, and audience claims from the
        presented JWT.

        - `type: optional "federated_identity_actor"`

          default: federated_identity_actor

        - `issuer: string`

        - `subject: string`

        - `audience: optional array of string`

        - `ip_address: optional string or null`

        - `user_agent: optional string or null`

      - `FederatedActor object`

        An external identity asserted by a trusted provider — a cloud-provider
        gateway or a customer-registered federation issuer — acting without an
        Anthropic-provisioned account or service account.

        - `type: optional "federated_actor"`

          default: federated_actor

        - `provider: Aws or Azure or Gcp or Oidc`

          - `Aws object`

            Asserting party: the AWS account the organization is bound to.

            - `type: optional "aws"`

              default: aws

            - `account_id: string`

            - `signed_principal: string`

              The AWS-signed ARN of the IAM principal that requested the token.

          - `Azure object`

            Asserting party: the Azure subscription the organization is bound to.

            - `type: optional "azure"`

              default: azure

            - `subscription_id: string`

          - `Gcp object`

            Asserting party: the GCP project the organization is bound to.

            - `type: optional "gcp"`

              default: gcp

            - `project_number: string`

          - `Oidc object`

            Asserting party: a customer-registered OIDC federation issuer.

            - `type: optional "oidc"`

              default: oidc

            - `issuer: optional string or null`

              The federation issuer's URL. Null when the presented credential failed verification.

        - `ip_address: optional string or null`

        - `subject: optional string or null`

          The provider's verified identifier for the caller; its form depends on the provider.

        - `user_agent: optional string or null`

      - `AttestedDeviceActor object`

        An attested mobile device authenticated via Apple App Attest.

        - `type: optional "attested_device_actor"`

          default: attested_device_actor

        - `external_client_id: string`

        - `kid_hash: string`

        - `ip_address: optional string or null`

        - `user_agent: optional string or null`

    - `oauth_app_id: string`

      Tagged ID of the updated app

    - `id: optional string`

      Unique identifier for the activity e.g. 'activity_abcd1234'

    - `created_at: optional string`

      When this activity occurred.

      format: date-time

    - `organization_id: optional string or null`

      Organization ID this activity is associated with

    - `organization_uuid: optional string or null`

      Organization UUID where the activity occurred. Null when the activity is not tied to an organization (for example, login and logout events or calls to the Compliance API).

    - `updates: optional array of object`

      The field-level changes applied in this update

      - `type: "apple_ios_attestation_environment" or "apple_ios_bundles" or "client_federation_rule_id" or 11 more`

        The OAuth app field that changed

        - `"apple_ios_attestation_environment"`

        - `"apple_ios_bundles"`

        - `"client_federation_rule_id"`

        - `"display_name"`

        - `"homepage_uri"`

        - `"logo_image_sha256"`

        - `"logo_uri"`

        - `"name"`

        - `"redirect_uris"`

        - `"scopes"`

        - `"status"`

        - `"unspecified"`

        - `"user_restrictions"`

        - `"verification_status"`

      - `current_value: string`

        Field value immediately after this change

      - `previous_value: string`

        Field value immediately before this change

  - `PlatformOAuthConnectionGranted object`

    A member of the organization approved an OAuth app's request to connect, creating a new OAuth connection.

    - `type: optional "platform_oauth_connection_granted"`

      default: platform_oauth_connection_granted

    - `actor: APIActor or UserActor or UnauthenticatedUserActor or 9 more`

      - `APIActor object`

        - `type: optional "api_actor"`

          default: api_actor

        - `api_key_id: string`

        - `ip_address: string`

        - `user_agent: string`

      - `UserActor object`

        - `type: optional "user_actor"`

          default: user_actor

        - `email_address: string`

          format: email

        - `ip_address: string`

        - `user_agent: string`

        - `user_id: string`

      - `UnauthenticatedUserActor object`

        - `type: optional "unauthenticated_user_actor"`

          default: unauthenticated_user_actor

        - `ip_address: string`

        - `user_agent: string`

        - `unauthenticated_email_address: optional string or null`

          format: email

      - `AnthropicActor object`

        - `type: optional "anthropic_actor"`

          default: anthropic_actor

        - `email_address: optional string or null`

          format: email

      - `SystemActor object`

        Automated background processing performed by Anthropic systems, acting
        without a user or customer credential.

        - `type: optional "system_actor"`

          default: system_actor

        - `service: optional string or null`

          Name of the automated process that performed the action, when known.

      - `AgentActor object`

        An agent acting under its own identity rather than a user's.

        - `type: optional "agent_actor"`

          default: agent_actor

        - `agent_id: string`

          The agent's ID, such as "cagt_01HX...".

      - `AdminAPIKeyActor object`

        - `type: optional "admin_api_key_actor"`

          default: admin_api_key_actor

        - `admin_api_key_id: string`

        - `ip_address: string`

        - `user_agent: string`

      - `ServiceAccountActor object`

        - `type: optional "service_account_actor"`

          default: service_account_actor

        - `ip_address: string`

        - `service_account_id: string`

        - `user_agent: string`

      - `ScimDirectorySyncActor object`

        - `type: optional "scim_directory_sync_actor"`

          default: scim_directory_sync_actor

        - `directory_id: string`

        - `workos_event_id: string`

        - `idp_connection_type: optional string or null`

      - `FederatedIdentityActor object`

        A federated external workload authenticated via a verified OIDC token.

        Carries the verified issuer, subject, and audience claims from the
        presented JWT.

        - `type: optional "federated_identity_actor"`

          default: federated_identity_actor

        - `issuer: string`

        - `subject: string`

        - `audience: optional array of string`

        - `ip_address: optional string or null`

        - `user_agent: optional string or null`

      - `FederatedActor object`

        An external identity asserted by a trusted provider — a cloud-provider
        gateway or a customer-registered federation issuer — acting without an
        Anthropic-provisioned account or service account.

        - `type: optional "federated_actor"`

          default: federated_actor

        - `provider: Aws or Azure or Gcp or Oidc`

          - `Aws object`

            Asserting party: the AWS account the organization is bound to.

            - `type: optional "aws"`

              default: aws

            - `account_id: string`

            - `signed_principal: string`

              The AWS-signed ARN of the IAM principal that requested the token.

          - `Azure object`

            Asserting party: the Azure subscription the organization is bound to.

            - `type: optional "azure"`

              default: azure

            - `subscription_id: string`

          - `Gcp object`

            Asserting party: the GCP project the organization is bound to.

            - `type: optional "gcp"`

              default: gcp

            - `project_number: string`

          - `Oidc object`

            Asserting party: a customer-registered OIDC federation issuer.

            - `type: optional "oidc"`

              default: oidc

            - `issuer: optional string or null`

              The federation issuer's URL. Null when the presented credential failed verification.

        - `ip_address: optional string or null`

        - `subject: optional string or null`

          The provider's verified identifier for the caller; its form depends on the provider.

        - `user_agent: optional string or null`

      - `AttestedDeviceActor object`

        An attested mobile device authenticated via Apple App Attest.

        - `type: optional "attested_device_actor"`

          default: attested_device_actor

        - `external_client_id: string`

        - `kid_hash: string`

        - `ip_address: optional string or null`

        - `user_agent: optional string or null`

    - `oauth_client_id: string`

      OAuth client ID of the app the connection was granted to: either a tagged ID (clid_…), which may belong to an app another organization registered, or an untagged UUID

    - `oauth_connection_id: string`

      Tagged ID of the granted OAuth connection

    - `id: optional string`

      Unique identifier for the activity e.g. 'activity_abcd1234'

    - `created_at: optional string`

      When this activity occurred.

      format: date-time

    - `organization_id: optional string or null`

      Organization ID this activity is associated with

    - `organization_uuid: optional string or null`

      Organization UUID where the activity occurred. Null when the activity is not tied to an organization (for example, login and logout events or calls to the Compliance API).

  - `PlatformOAuthConnectionRevoked object`

    An OAuth connection, the consent given to an OAuth app, was revoked, so the app can no longer get new tokens through it. Not every revocation is recorded. One by the app, or by the organization that registered the app, is recorded, if at all, only in that organization.

    - `type: optional "platform_oauth_connection_revoked"`

      default: platform_oauth_connection_revoked

    - `actor: APIActor or UserActor or UnauthenticatedUserActor or 9 more`

      - `APIActor object`

        - `type: optional "api_actor"`

          default: api_actor

        - `api_key_id: string`

        - `ip_address: string`

        - `user_agent: string`

      - `UserActor object`

        - `type: optional "user_actor"`

          default: user_actor

        - `email_address: string`

          format: email

        - `ip_address: string`

        - `user_agent: string`

        - `user_id: string`

      - `UnauthenticatedUserActor object`

        - `type: optional "unauthenticated_user_actor"`

          default: unauthenticated_user_actor

        - `ip_address: string`

        - `user_agent: string`

        - `unauthenticated_email_address: optional string or null`

          format: email

      - `AnthropicActor object`

        - `type: optional "anthropic_actor"`

          default: anthropic_actor

        - `email_address: optional string or null`

          format: email

      - `SystemActor object`

        Automated background processing performed by Anthropic systems, acting
        without a user or customer credential.

        - `type: optional "system_actor"`

          default: system_actor

        - `service: optional string or null`

          Name of the automated process that performed the action, when known.

      - `AgentActor object`

        An agent acting under its own identity rather than a user's.

        - `type: optional "agent_actor"`

          default: agent_actor

        - `agent_id: string`

          The agent's ID, such as "cagt_01HX...".

      - `AdminAPIKeyActor object`

        - `type: optional "admin_api_key_actor"`

          default: admin_api_key_actor

        - `admin_api_key_id: string`

        - `ip_address: string`

        - `user_agent: string`

      - `ServiceAccountActor object`

        - `type: optional "service_account_actor"`

          default: service_account_actor

        - `ip_address: string`

        - `service_account_id: string`

        - `user_agent: string`

      - `ScimDirectorySyncActor object`

        - `type: optional "scim_directory_sync_actor"`

          default: scim_directory_sync_actor

        - `directory_id: string`

        - `workos_event_id: string`

        - `idp_connection_type: optional string or null`

      - `FederatedIdentityActor object`

        A federated external workload authenticated via a verified OIDC token.

        Carries the verified issuer, subject, and audience claims from the
        presented JWT.

        - `type: optional "federated_identity_actor"`

          default: federated_identity_actor

        - `issuer: string`

        - `subject: string`

        - `audience: optional array of string`

        - `ip_address: optional string or null`

        - `user_agent: optional string or null`

      - `FederatedActor object`

        An external identity asserted by a trusted provider — a cloud-provider
        gateway or a customer-registered federation issuer — acting without an
        Anthropic-provisioned account or service account.

        - `type: optional "federated_actor"`

          default: federated_actor

        - `provider: Aws or Azure or Gcp or Oidc`

          - `Aws object`

            Asserting party: the AWS account the organization is bound to.

            - `type: optional "aws"`

              default: aws

            - `account_id: string`

            - `signed_principal: string`

              The AWS-signed ARN of the IAM principal that requested the token.

          - `Azure object`

            Asserting party: the Azure subscription the organization is bound to.

            - `type: optional "azure"`

              default: azure

            - `subscription_id: string`

          - `Gcp object`

            Asserting party: the GCP project the organization is bound to.

            - `type: optional "gcp"`

              default: gcp

            - `project_number: string`

          - `Oidc object`

            Asserting party: a customer-registered OIDC federation issuer.

            - `type: optional "oidc"`

              default: oidc

            - `issuer: optional string or null`

              The federation issuer's URL. Null when the presented credential failed verification.

        - `ip_address: optional string or null`

        - `subject: optional string or null`

          The provider's verified identifier for the caller; its form depends on the provider.

        - `user_agent: optional string or null`

      - `AttestedDeviceActor object`

        An attested mobile device authenticated via Apple App Attest.

        - `type: optional "attested_device_actor"`

          default: attested_device_actor

        - `external_client_id: string`

        - `kid_hash: string`

        - `ip_address: optional string or null`

        - `user_agent: optional string or null`

    - `oauth_client_id: string`

      OAuth client ID of the app the connection was granted to: either a tagged ID (clid_…), which may belong to an app another organization registered, or an untagged UUID

    - `oauth_connection_id: string`

      Tagged ID of the revoked OAuth connection

    - `id: optional string`

      Unique identifier for the activity e.g. 'activity_abcd1234'

    - `created_at: optional string`

      When this activity occurred.

      format: date-time

    - `organization_id: optional string or null`

      Organization ID this activity is associated with

    - `organization_uuid: optional string or null`

      Organization UUID where the activity occurred. Null when the activity is not tied to an organization (for example, login and logout events or calls to the Compliance API).

    - `reason: optional "refresh_token_reused" or "superseded" or "unspecified" or null`

      Why the connection was revoked. `superseded`: a member's newer approval of the same app ended this connection; the record's actor is that member. `refresh_token_reused`: a refresh token issued through this connection was presented after it had already been replaced or revoked; the actor is a system actor, because no person acted. Absent when a person revoked the connection directly (the actor says who), when the app itself revoked it, when a system actor revoked it for a reason not listed here, and on older records. Values may be added over time; treat an unrecognized value as another reason. `unspecified` is never recorded.

      - `"refresh_token_reused"`

      - `"superseded"`

      - `"unspecified"`

  - `PlatformOrganizationCreated object`

    An owner of the organization created a Claude Console organization under the same parent organization.

    - `type: optional "platform_organization_created"`

      default: platform_organization_created

    - `actor: APIActor or UserActor or UnauthenticatedUserActor or 9 more`

      - `APIActor object`

        - `type: optional "api_actor"`

          default: api_actor

        - `api_key_id: string`

        - `ip_address: string`

        - `user_agent: string`

      - `UserActor object`

        - `type: optional "user_actor"`

          default: user_actor

        - `email_address: string`

          format: email

        - `ip_address: string`

        - `user_agent: string`

        - `user_id: string`

      - `UnauthenticatedUserActor object`

        - `type: optional "unauthenticated_user_actor"`

          default: unauthenticated_user_actor

        - `ip_address: string`

        - `user_agent: string`

        - `unauthenticated_email_address: optional string or null`

          format: email

      - `AnthropicActor object`

        - `type: optional "anthropic_actor"`

          default: anthropic_actor

        - `email_address: optional string or null`

          format: email

      - `SystemActor object`

        Automated background processing performed by Anthropic systems, acting
        without a user or customer credential.

        - `type: optional "system_actor"`

          default: system_actor

        - `service: optional string or null`

          Name of the automated process that performed the action, when known.

      - `AgentActor object`

        An agent acting under its own identity rather than a user's.

        - `type: optional "agent_actor"`

          default: agent_actor

        - `agent_id: string`

          The agent's ID, such as "cagt_01HX...".

      - `AdminAPIKeyActor object`

        - `type: optional "admin_api_key_actor"`

          default: admin_api_key_actor

        - `admin_api_key_id: string`

        - `ip_address: string`

        - `user_agent: string`

      - `ServiceAccountActor object`

        - `type: optional "service_account_actor"`

          default: service_account_actor

        - `ip_address: string`

        - `service_account_id: string`

        - `user_agent: string`

      - `ScimDirectorySyncActor object`

        - `type: optional "scim_directory_sync_actor"`

          default: scim_directory_sync_actor

        - `directory_id: string`

        - `workos_event_id: string`

        - `idp_connection_type: optional string or null`

      - `FederatedIdentityActor object`

        A federated external workload authenticated via a verified OIDC token.

        Carries the verified issuer, subject, and audience claims from the
        presented JWT.

        - `type: optional "federated_identity_actor"`

          default: federated_identity_actor

        - `issuer: string`

        - `subject: string`

        - `audience: optional array of string`

        - `ip_address: optional string or null`

        - `user_agent: optional string or null`

      - `FederatedActor object`

        An external identity asserted by a trusted provider — a cloud-provider
        gateway or a customer-registered federation issuer — acting without an
        Anthropic-provisioned account or service account.

        - `type: optional "federated_actor"`

          default: federated_actor

        - `provider: Aws or Azure or Gcp or Oidc`

          - `Aws object`

            Asserting party: the AWS account the organization is bound to.

            - `type: optional "aws"`

              default: aws

            - `account_id: string`

            - `signed_principal: string`

              The AWS-signed ARN of the IAM principal that requested the token.

          - `Azure object`

            Asserting party: the Azure subscription the organization is bound to.

            - `type: optional "azure"`

              default: azure

            - `subscription_id: string`

          - `Gcp object`

            Asserting party: the GCP project the organization is bound to.

            - `type: optional "gcp"`

              default: gcp

            - `project_number: string`

          - `Oidc object`

            Asserting party: a customer-registered OIDC federation issuer.

            - `type: optional "oidc"`

              default: oidc

            - `issuer: optional string or null`

              The federation issuer's URL. Null when the presented credential failed verification.

        - `ip_address: optional string or null`

        - `subject: optional string or null`

          The provider's verified identifier for the caller; its form depends on the provider.

        - `user_agent: optional string or null`

      - `AttestedDeviceActor object`

        An attested mobile device authenticated via Apple App Attest.

        - `type: optional "attested_device_actor"`

          default: attested_device_actor

        - `external_client_id: string`

        - `kid_hash: string`

        - `ip_address: optional string or null`

        - `user_agent: optional string or null`

    - `admin_email: string`

      The email address of the new organization's initial administrator.

    - `parent_organization_id: string`

      The parent organization both organizations belong to, e.g. "parent_org_01HX...".

    - `id: optional string`

      Unique identifier for the activity e.g. 'activity_abcd1234'

    - `created_at: optional string`

      When this activity occurred.

      format: date-time

    - `created_organization_uuid: optional string or null`

      The UUID of the Claude Console organization that was created. Not set on events recorded before this field existed.

    - `organization_id: optional string or null`

      Organization ID this activity is associated with

    - `organization_uuid: optional string or null`

      Organization UUID where the activity occurred. Null when the activity is not tied to an organization (for example, login and logout events or calls to the Compliance API).

    - `created_organization_id: string`

      **Deprecated**

      The Claude Console organization that was created, e.g. "org_01HX...". Deprecated: use created_organization_uuid instead.

  - `PlatformPluginDirectorySubmissionCreated object`

    A plugin directory submission was created on the API platform. A plugin directory submission is a request to list a plugin in the public plugin directory.

    - `type: optional "platform_plugin_directory_submission_created"`

      default: platform_plugin_directory_submission_created

    - `actor: APIActor or UserActor or UnauthenticatedUserActor or 9 more`

      - `APIActor object`

        - `type: optional "api_actor"`

          default: api_actor

        - `api_key_id: string`

        - `ip_address: string`

        - `user_agent: string`

      - `UserActor object`

        - `type: optional "user_actor"`

          default: user_actor

        - `email_address: string`

          format: email

        - `ip_address: string`

        - `user_agent: string`

        - `user_id: string`

      - `UnauthenticatedUserActor object`

        - `type: optional "unauthenticated_user_actor"`

          default: unauthenticated_user_actor

        - `ip_address: string`

        - `user_agent: string`

        - `unauthenticated_email_address: optional string or null`

          format: email

      - `AnthropicActor object`

        - `type: optional "anthropic_actor"`

          default: anthropic_actor

        - `email_address: optional string or null`

          format: email

      - `SystemActor object`

        Automated background processing performed by Anthropic systems, acting
        without a user or customer credential.

        - `type: optional "system_actor"`

          default: system_actor

        - `service: optional string or null`

          Name of the automated process that performed the action, when known.

      - `AgentActor object`

        An agent acting under its own identity rather than a user's.

        - `type: optional "agent_actor"`

          default: agent_actor

        - `agent_id: string`

          The agent's ID, such as "cagt_01HX...".

      - `AdminAPIKeyActor object`

        - `type: optional "admin_api_key_actor"`

          default: admin_api_key_actor

        - `admin_api_key_id: string`

        - `ip_address: string`

        - `user_agent: string`

      - `ServiceAccountActor object`

        - `type: optional "service_account_actor"`

          default: service_account_actor

        - `ip_address: string`

        - `service_account_id: string`

        - `user_agent: string`

      - `ScimDirectorySyncActor object`

        - `type: optional "scim_directory_sync_actor"`

          default: scim_directory_sync_actor

        - `directory_id: string`

        - `workos_event_id: string`

        - `idp_connection_type: optional string or null`

      - `FederatedIdentityActor object`

        A federated external workload authenticated via a verified OIDC token.

        Carries the verified issuer, subject, and audience claims from the
        presented JWT.

        - `type: optional "federated_identity_actor"`

          default: federated_identity_actor

        - `issuer: string`

        - `subject: string`

        - `audience: optional array of string`

        - `ip_address: optional string or null`

        - `user_agent: optional string or null`

      - `FederatedActor object`

        An external identity asserted by a trusted provider — a cloud-provider
        gateway or a customer-registered federation issuer — acting without an
        Anthropic-provisioned account or service account.

        - `type: optional "federated_actor"`

          default: federated_actor

        - `provider: Aws or Azure or Gcp or Oidc`

          - `Aws object`

            Asserting party: the AWS account the organization is bound to.

            - `type: optional "aws"`

              default: aws

            - `account_id: string`

            - `signed_principal: string`

              The AWS-signed ARN of the IAM principal that requested the token.

          - `Azure object`

            Asserting party: the Azure subscription the organization is bound to.

            - `type: optional "azure"`

              default: azure

            - `subscription_id: string`

          - `Gcp object`

            Asserting party: the GCP project the organization is bound to.

            - `type: optional "gcp"`

              default: gcp

            - `project_number: string`

          - `Oidc object`

            Asserting party: a customer-registered OIDC federation issuer.

            - `type: optional "oidc"`

              default: oidc

            - `issuer: optional string or null`

              The federation issuer's URL. Null when the presented credential failed verification.

        - `ip_address: optional string or null`

        - `subject: optional string or null`

          The provider's verified identifier for the caller; its form depends on the provider.

        - `user_agent: optional string or null`

      - `AttestedDeviceActor object`

        An attested mobile device authenticated via Apple App Attest.

        - `type: optional "attested_device_actor"`

          default: attested_device_actor

        - `external_client_id: string`

        - `kid_hash: string`

        - `ip_address: optional string or null`

        - `user_agent: optional string or null`

    - `plugin_name: string`

      The name of the plugin being submitted.

    - `submission_id: string`

      The submission that was created, e.g. "psub_01HX...".

    - `id: optional string`

      Unique identifier for the activity e.g. 'activity_abcd1234'

    - `created_at: optional string`

      When this activity occurred.

      format: date-time

    - `organization_id: optional string or null`

      Organization ID this activity is associated with

    - `organization_uuid: optional string or null`

      Organization UUID where the activity occurred. Null when the activity is not tied to an organization (for example, login and logout events or calls to the Compliance API).

  - `PlatformPluginDirectorySubmissionDeleted object`

    A plugin directory submission was deleted on the API platform.

    - `type: optional "platform_plugin_directory_submission_deleted"`

      default: platform_plugin_directory_submission_deleted

    - `actor: APIActor or UserActor or UnauthenticatedUserActor or 9 more`

      - `APIActor object`

        - `type: optional "api_actor"`

          default: api_actor

        - `api_key_id: string`

        - `ip_address: string`

        - `user_agent: string`

      - `UserActor object`

        - `type: optional "user_actor"`

          default: user_actor

        - `email_address: string`

          format: email

        - `ip_address: string`

        - `user_agent: string`

        - `user_id: string`

      - `UnauthenticatedUserActor object`

        - `type: optional "unauthenticated_user_actor"`

          default: unauthenticated_user_actor

        - `ip_address: string`

        - `user_agent: string`

        - `unauthenticated_email_address: optional string or null`

          format: email

      - `AnthropicActor object`

        - `type: optional "anthropic_actor"`

          default: anthropic_actor

        - `email_address: optional string or null`

          format: email

      - `SystemActor object`

        Automated background processing performed by Anthropic systems, acting
        without a user or customer credential.

        - `type: optional "system_actor"`

          default: system_actor

        - `service: optional string or null`

          Name of the automated process that performed the action, when known.

      - `AgentActor object`

        An agent acting under its own identity rather than a user's.

        - `type: optional "agent_actor"`

          default: agent_actor

        - `agent_id: string`

          The agent's ID, such as "cagt_01HX...".

      - `AdminAPIKeyActor object`

        - `type: optional "admin_api_key_actor"`

          default: admin_api_key_actor

        - `admin_api_key_id: string`

        - `ip_address: string`

        - `user_agent: string`

      - `ServiceAccountActor object`

        - `type: optional "service_account_actor"`

          default: service_account_actor

        - `ip_address: string`

        - `service_account_id: string`

        - `user_agent: string`

      - `ScimDirectorySyncActor object`

        - `type: optional "scim_directory_sync_actor"`

          default: scim_directory_sync_actor

        - `directory_id: string`

        - `workos_event_id: string`

        - `idp_connection_type: optional string or null`

      - `FederatedIdentityActor object`

        A federated external workload authenticated via a verified OIDC token.

        Carries the verified issuer, subject, and audience claims from the
        presented JWT.

        - `type: optional "federated_identity_actor"`

          default: federated_identity_actor

        - `issuer: string`

        - `subject: string`

        - `audience: optional array of string`

        - `ip_address: optional string or null`

        - `user_agent: optional string or null`

      - `FederatedActor object`

        An external identity asserted by a trusted provider — a cloud-provider
        gateway or a customer-registered federation issuer — acting without an
        Anthropic-provisioned account or service account.

        - `type: optional "federated_actor"`

          default: federated_actor

        - `provider: Aws or Azure or Gcp or Oidc`

          - `Aws object`

            Asserting party: the AWS account the organization is bound to.

            - `type: optional "aws"`

              default: aws

            - `account_id: string`

            - `signed_principal: string`

              The AWS-signed ARN of the IAM principal that requested the token.

          - `Azure object`

            Asserting party: the Azure subscription the organization is bound to.

            - `type: optional "azure"`

              default: azure

            - `subscription_id: string`

          - `Gcp object`

            Asserting party: the GCP project the organization is bound to.

            - `type: optional "gcp"`

              default: gcp

            - `project_number: string`

          - `Oidc object`

            Asserting party: a customer-registered OIDC federation issuer.

            - `type: optional "oidc"`

              default: oidc

            - `issuer: optional string or null`

              The federation issuer's URL. Null when the presented credential failed verification.

        - `ip_address: optional string or null`

        - `subject: optional string or null`

          The provider's verified identifier for the caller; its form depends on the provider.

        - `user_agent: optional string or null`

      - `AttestedDeviceActor object`

        An attested mobile device authenticated via Apple App Attest.

        - `type: optional "attested_device_actor"`

          default: attested_device_actor

        - `external_client_id: string`

        - `kid_hash: string`

        - `ip_address: optional string or null`

        - `user_agent: optional string or null`

    - `submission_id: string`

      The submission that was deleted, e.g. "psub_01HX...".

    - `id: optional string`

      Unique identifier for the activity e.g. 'activity_abcd1234'

    - `created_at: optional string`

      When this activity occurred.

      format: date-time

    - `organization_id: optional string or null`

      Organization ID this activity is associated with

    - `organization_uuid: optional string or null`

      Organization UUID where the activity occurred. Null when the activity is not tied to an organization (for example, login and logout events or calls to the Compliance API).

  - `PlatformPluginDirectorySubmissionUpdated object`

    A plugin directory submission was updated on the API platform.

    - `type: optional "platform_plugin_directory_submission_updated"`

      default: platform_plugin_directory_submission_updated

    - `actor: APIActor or UserActor or UnauthenticatedUserActor or 9 more`

      - `APIActor object`

        - `type: optional "api_actor"`

          default: api_actor

        - `api_key_id: string`

        - `ip_address: string`

        - `user_agent: string`

      - `UserActor object`

        - `type: optional "user_actor"`

          default: user_actor

        - `email_address: string`

          format: email

        - `ip_address: string`

        - `user_agent: string`

        - `user_id: string`

      - `UnauthenticatedUserActor object`

        - `type: optional "unauthenticated_user_actor"`

          default: unauthenticated_user_actor

        - `ip_address: string`

        - `user_agent: string`

        - `unauthenticated_email_address: optional string or null`

          format: email

      - `AnthropicActor object`

        - `type: optional "anthropic_actor"`

          default: anthropic_actor

        - `email_address: optional string or null`

          format: email

      - `SystemActor object`

        Automated background processing performed by Anthropic systems, acting
        without a user or customer credential.

        - `type: optional "system_actor"`

          default: system_actor

        - `service: optional string or null`

          Name of the automated process that performed the action, when known.

      - `AgentActor object`

        An agent acting under its own identity rather than a user's.

        - `type: optional "agent_actor"`

          default: agent_actor

        - `agent_id: string`

          The agent's ID, such as "cagt_01HX...".

      - `AdminAPIKeyActor object`

        - `type: optional "admin_api_key_actor"`

          default: admin_api_key_actor

        - `admin_api_key_id: string`

        - `ip_address: string`

        - `user_agent: string`

      - `ServiceAccountActor object`

        - `type: optional "service_account_actor"`

          default: service_account_actor

        - `ip_address: string`

        - `service_account_id: string`

        - `user_agent: string`

      - `ScimDirectorySyncActor object`

        - `type: optional "scim_directory_sync_actor"`

          default: scim_directory_sync_actor

        - `directory_id: string`

        - `workos_event_id: string`

        - `idp_connection_type: optional string or null`

      - `FederatedIdentityActor object`

        A federated external workload authenticated via a verified OIDC token.

        Carries the verified issuer, subject, and audience claims from the
        presented JWT.

        - `type: optional "federated_identity_actor"`

          default: federated_identity_actor

        - `issuer: string`

        - `subject: string`

        - `audience: optional array of string`

        - `ip_address: optional string or null`

        - `user_agent: optional string or null`

      - `FederatedActor object`

        An external identity asserted by a trusted provider — a cloud-provider
        gateway or a customer-registered federation issuer — acting without an
        Anthropic-provisioned account or service account.

        - `type: optional "federated_actor"`

          default: federated_actor

        - `provider: Aws or Azure or Gcp or Oidc`

          - `Aws object`

            Asserting party: the AWS account the organization is bound to.

            - `type: optional "aws"`

              default: aws

            - `account_id: string`

            - `signed_principal: string`

              The AWS-signed ARN of the IAM principal that requested the token.

          - `Azure object`

            Asserting party: the Azure subscription the organization is bound to.

            - `type: optional "azure"`

              default: azure

            - `subscription_id: string`

          - `Gcp object`

            Asserting party: the GCP project the organization is bound to.

            - `type: optional "gcp"`

              default: gcp

            - `project_number: string`

          - `Oidc object`

            Asserting party: a customer-registered OIDC federation issuer.

            - `type: optional "oidc"`

              default: oidc

            - `issuer: optional string or null`

              The federation issuer's URL. Null when the presented credential failed verification.

        - `ip_address: optional string or null`

        - `subject: optional string or null`

          The provider's verified identifier for the caller; its form depends on the provider.

        - `user_agent: optional string or null`

      - `AttestedDeviceActor object`

        An attested mobile device authenticated via Apple App Attest.

        - `type: optional "attested_device_actor"`

          default: attested_device_actor

        - `external_client_id: string`

        - `kid_hash: string`

        - `ip_address: optional string or null`

        - `user_agent: optional string or null`

    - `status: string`

      The submission's status after the update.

    - `submission_id: string`

      The submission that was updated, e.g. "psub_01HX...".

    - `id: optional string`

      Unique identifier for the activity e.g. 'activity_abcd1234'

    - `created_at: optional string`

      When this activity occurred.

      format: date-time

    - `organization_id: optional string or null`

      Organization ID this activity is associated with

    - `organization_uuid: optional string or null`

      Organization UUID where the activity occurred. Null when the activity is not tied to an organization (for example, login and logout events or calls to the Compliance API).

  - `PlatformPrepaidCreditsPurchased object`

    Prepaid credits were purchased for the organization.

    - `type: optional "platform_prepaid_credits_purchased"`

      default: platform_prepaid_credits_purchased

    - `actor: APIActor or UserActor or UnauthenticatedUserActor or 9 more`

      - `APIActor object`

        - `type: optional "api_actor"`

          default: api_actor

        - `api_key_id: string`

        - `ip_address: string`

        - `user_agent: string`

      - `UserActor object`

        - `type: optional "user_actor"`

          default: user_actor

        - `email_address: string`

          format: email

        - `ip_address: string`

        - `user_agent: string`

        - `user_id: string`

      - `UnauthenticatedUserActor object`

        - `type: optional "unauthenticated_user_actor"`

          default: unauthenticated_user_actor

        - `ip_address: string`

        - `user_agent: string`

        - `unauthenticated_email_address: optional string or null`

          format: email

      - `AnthropicActor object`

        - `type: optional "anthropic_actor"`

          default: anthropic_actor

        - `email_address: optional string or null`

          format: email

      - `SystemActor object`

        Automated background processing performed by Anthropic systems, acting
        without a user or customer credential.

        - `type: optional "system_actor"`

          default: system_actor

        - `service: optional string or null`

          Name of the automated process that performed the action, when known.

      - `AgentActor object`

        An agent acting under its own identity rather than a user's.

        - `type: optional "agent_actor"`

          default: agent_actor

        - `agent_id: string`

          The agent's ID, such as "cagt_01HX...".

      - `AdminAPIKeyActor object`

        - `type: optional "admin_api_key_actor"`

          default: admin_api_key_actor

        - `admin_api_key_id: string`

        - `ip_address: string`

        - `user_agent: string`

      - `ServiceAccountActor object`

        - `type: optional "service_account_actor"`

          default: service_account_actor

        - `ip_address: string`

        - `service_account_id: string`

        - `user_agent: string`

      - `ScimDirectorySyncActor object`

        - `type: optional "scim_directory_sync_actor"`

          default: scim_directory_sync_actor

        - `directory_id: string`

        - `workos_event_id: string`

        - `idp_connection_type: optional string or null`

      - `FederatedIdentityActor object`

        A federated external workload authenticated via a verified OIDC token.

        Carries the verified issuer, subject, and audience claims from the
        presented JWT.

        - `type: optional "federated_identity_actor"`

          default: federated_identity_actor

        - `issuer: string`

        - `subject: string`

        - `audience: optional array of string`

        - `ip_address: optional string or null`

        - `user_agent: optional string or null`

      - `FederatedActor object`

        An external identity asserted by a trusted provider — a cloud-provider
        gateway or a customer-registered federation issuer — acting without an
        Anthropic-provisioned account or service account.

        - `type: optional "federated_actor"`

          default: federated_actor

        - `provider: Aws or Azure or Gcp or Oidc`

          - `Aws object`

            Asserting party: the AWS account the organization is bound to.

            - `type: optional "aws"`

              default: aws

            - `account_id: string`

            - `signed_principal: string`

              The AWS-signed ARN of the IAM principal that requested the token.

          - `Azure object`

            Asserting party: the Azure subscription the organization is bound to.

            - `type: optional "azure"`

              default: azure

            - `subscription_id: string`

          - `Gcp object`

            Asserting party: the GCP project the organization is bound to.

            - `type: optional "gcp"`

              default: gcp

            - `project_number: string`

          - `Oidc object`

            Asserting party: a customer-registered OIDC federation issuer.

            - `type: optional "oidc"`

              default: oidc

            - `issuer: optional string or null`

              The federation issuer's URL. Null when the presented credential failed verification.

        - `ip_address: optional string or null`

        - `subject: optional string or null`

          The provider's verified identifier for the caller; its form depends on the provider.

        - `user_agent: optional string or null`

      - `AttestedDeviceActor object`

        An attested mobile device authenticated via Apple App Attest.

        - `type: optional "attested_device_actor"`

          default: attested_device_actor

        - `external_client_id: string`

        - `kid_hash: string`

        - `ip_address: optional string or null`

        - `user_agent: optional string or null`

    - `amount_minor_units: number`

      The amount of credit granted by this purchase, in the smallest unit of `currency` (for example, cents when `currency` is "USD").

    - `currency: string`

      ISO 4217 currency code for the purchase, for example "USD".

    - `purchase_path: "api_credits" or "unspecified" or "usage_credits"`

      Which kind of credit was purchased: `api_credits` for API Console prepaid credits, or `usage_credits` for extra usage credits on a subscription plan.

      - `"api_credits"`

      - `"unspecified"`

      - `"usage_credits"`

    - `id: optional string`

      Unique identifier for the activity e.g. 'activity_abcd1234'

    - `bundle_id: optional string or null`

      The predefined credit bundle that was purchased, when the purchase was of a bundle rather than a custom amount.

    - `created_at: optional string`

      When this activity occurred.

      format: date-time

    - `organization_id: optional string or null`

      Organization ID this activity is associated with

    - `organization_uuid: optional string or null`

      Organization UUID where the activity occurred. Null when the activity is not tied to an organization (for example, login and logout events or calls to the Compliance API).

    - `purchase_id: optional string or null`

      The purchase that was paid, e.g. "cpur_01HX...".

  - `PlatformServiceAccountArchived object`

    A service account was archived.

    - `type: optional "platform_service_account_archived"`

      default: platform_service_account_archived

    - `actor: APIActor or UserActor or UnauthenticatedUserActor or 9 more`

      - `APIActor object`

        - `type: optional "api_actor"`

          default: api_actor

        - `api_key_id: string`

        - `ip_address: string`

        - `user_agent: string`

      - `UserActor object`

        - `type: optional "user_actor"`

          default: user_actor

        - `email_address: string`

          format: email

        - `ip_address: string`

        - `user_agent: string`

        - `user_id: string`

      - `UnauthenticatedUserActor object`

        - `type: optional "unauthenticated_user_actor"`

          default: unauthenticated_user_actor

        - `ip_address: string`

        - `user_agent: string`

        - `unauthenticated_email_address: optional string or null`

          format: email

      - `AnthropicActor object`

        - `type: optional "anthropic_actor"`

          default: anthropic_actor

        - `email_address: optional string or null`

          format: email

      - `SystemActor object`

        Automated background processing performed by Anthropic systems, acting
        without a user or customer credential.

        - `type: optional "system_actor"`

          default: system_actor

        - `service: optional string or null`

          Name of the automated process that performed the action, when known.

      - `AgentActor object`

        An agent acting under its own identity rather than a user's.

        - `type: optional "agent_actor"`

          default: agent_actor

        - `agent_id: string`

          The agent's ID, such as "cagt_01HX...".

      - `AdminAPIKeyActor object`

        - `type: optional "admin_api_key_actor"`

          default: admin_api_key_actor

        - `admin_api_key_id: string`

        - `ip_address: string`

        - `user_agent: string`

      - `ServiceAccountActor object`

        - `type: optional "service_account_actor"`

          default: service_account_actor

        - `ip_address: string`

        - `service_account_id: string`

        - `user_agent: string`

      - `ScimDirectorySyncActor object`

        - `type: optional "scim_directory_sync_actor"`

          default: scim_directory_sync_actor

        - `directory_id: string`

        - `workos_event_id: string`

        - `idp_connection_type: optional string or null`

      - `FederatedIdentityActor object`

        A federated external workload authenticated via a verified OIDC token.

        Carries the verified issuer, subject, and audience claims from the
        presented JWT.

        - `type: optional "federated_identity_actor"`

          default: federated_identity_actor

        - `issuer: string`

        - `subject: string`

        - `audience: optional array of string`

        - `ip_address: optional string or null`

        - `user_agent: optional string or null`

      - `FederatedActor object`

        An external identity asserted by a trusted provider — a cloud-provider
        gateway or a customer-registered federation issuer — acting without an
        Anthropic-provisioned account or service account.

        - `type: optional "federated_actor"`

          default: federated_actor

        - `provider: Aws or Azure or Gcp or Oidc`

          - `Aws object`

            Asserting party: the AWS account the organization is bound to.

            - `type: optional "aws"`

              default: aws

            - `account_id: string`

            - `signed_principal: string`

              The AWS-signed ARN of the IAM principal that requested the token.

          - `Azure object`

            Asserting party: the Azure subscription the organization is bound to.

            - `type: optional "azure"`

              default: azure

            - `subscription_id: string`

          - `Gcp object`

            Asserting party: the GCP project the organization is bound to.

            - `type: optional "gcp"`

              default: gcp

            - `project_number: string`

          - `Oidc object`

            Asserting party: a customer-registered OIDC federation issuer.

            - `type: optional "oidc"`

              default: oidc

            - `issuer: optional string or null`

              The federation issuer's URL. Null when the presented credential failed verification.

        - `ip_address: optional string or null`

        - `subject: optional string or null`

          The provider's verified identifier for the caller; its form depends on the provider.

        - `user_agent: optional string or null`

      - `AttestedDeviceActor object`

        An attested mobile device authenticated via Apple App Attest.

        - `type: optional "attested_device_actor"`

          default: attested_device_actor

        - `external_client_id: string`

        - `kid_hash: string`

        - `ip_address: optional string or null`

        - `user_agent: optional string or null`

    - `service_account_id: string`

      Tagged ID of the archived service account

    - `id: optional string`

      Unique identifier for the activity e.g. 'activity_abcd1234'

    - `created_at: optional string`

      When this activity occurred.

      format: date-time

    - `organization_id: optional string or null`

      Organization ID this activity is associated with

    - `organization_uuid: optional string or null`

      Organization UUID where the activity occurred. Null when the activity is not tied to an organization (for example, login and logout events or calls to the Compliance API).

  - `PlatformServiceAccountCreated object`

    A service account was created.

    - `type: optional "platform_service_account_created"`

      default: platform_service_account_created

    - `actor: APIActor or UserActor or UnauthenticatedUserActor or 9 more`

      - `APIActor object`

        - `type: optional "api_actor"`

          default: api_actor

        - `api_key_id: string`

        - `ip_address: string`

        - `user_agent: string`

      - `UserActor object`

        - `type: optional "user_actor"`

          default: user_actor

        - `email_address: string`

          format: email

        - `ip_address: string`

        - `user_agent: string`

        - `user_id: string`

      - `UnauthenticatedUserActor object`

        - `type: optional "unauthenticated_user_actor"`

          default: unauthenticated_user_actor

        - `ip_address: string`

        - `user_agent: string`

        - `unauthenticated_email_address: optional string or null`

          format: email

      - `AnthropicActor object`

        - `type: optional "anthropic_actor"`

          default: anthropic_actor

        - `email_address: optional string or null`

          format: email

      - `SystemActor object`

        Automated background processing performed by Anthropic systems, acting
        without a user or customer credential.

        - `type: optional "system_actor"`

          default: system_actor

        - `service: optional string or null`

          Name of the automated process that performed the action, when known.

      - `AgentActor object`

        An agent acting under its own identity rather than a user's.

        - `type: optional "agent_actor"`

          default: agent_actor

        - `agent_id: string`

          The agent's ID, such as "cagt_01HX...".

      - `AdminAPIKeyActor object`

        - `type: optional "admin_api_key_actor"`

          default: admin_api_key_actor

        - `admin_api_key_id: string`

        - `ip_address: string`

        - `user_agent: string`

      - `ServiceAccountActor object`

        - `type: optional "service_account_actor"`

          default: service_account_actor

        - `ip_address: string`

        - `service_account_id: string`

        - `user_agent: string`

      - `ScimDirectorySyncActor object`

        - `type: optional "scim_directory_sync_actor"`

          default: scim_directory_sync_actor

        - `directory_id: string`

        - `workos_event_id: string`

        - `idp_connection_type: optional string or null`

      - `FederatedIdentityActor object`

        A federated external workload authenticated via a verified OIDC token.

        Carries the verified issuer, subject, and audience claims from the
        presented JWT.

        - `type: optional "federated_identity_actor"`

          default: federated_identity_actor

        - `issuer: string`

        - `subject: string`

        - `audience: optional array of string`

        - `ip_address: optional string or null`

        - `user_agent: optional string or null`

      - `FederatedActor object`

        An external identity asserted by a trusted provider — a cloud-provider
        gateway or a customer-registered federation issuer — acting without an
        Anthropic-provisioned account or service account.

        - `type: optional "federated_actor"`

          default: federated_actor

        - `provider: Aws or Azure or Gcp or Oidc`

          - `Aws object`

            Asserting party: the AWS account the organization is bound to.

            - `type: optional "aws"`

              default: aws

            - `account_id: string`

            - `signed_principal: string`

              The AWS-signed ARN of the IAM principal that requested the token.

          - `Azure object`

            Asserting party: the Azure subscription the organization is bound to.

            - `type: optional "azure"`

              default: azure

            - `subscription_id: string`

          - `Gcp object`

            Asserting party: the GCP project the organization is bound to.

            - `type: optional "gcp"`

              default: gcp

            - `project_number: string`

          - `Oidc object`

            Asserting party: a customer-registered OIDC federation issuer.

            - `type: optional "oidc"`

              default: oidc

            - `issuer: optional string or null`

              The federation issuer's URL. Null when the presented credential failed verification.

        - `ip_address: optional string or null`

        - `subject: optional string or null`

          The provider's verified identifier for the caller; its form depends on the provider.

        - `user_agent: optional string or null`

      - `AttestedDeviceActor object`

        An attested mobile device authenticated via Apple App Attest.

        - `type: optional "attested_device_actor"`

          default: attested_device_actor

        - `external_client_id: string`

        - `kid_hash: string`

        - `ip_address: optional string or null`

        - `user_agent: optional string or null`

    - `organization_role: string`

      Organization role the service account was created with — typically "admin" or "developer". A role this service does not recognize is recorded verbatim.

    - `service_account_id: string`

      Tagged ID of the created service account, e.g. "svac_..."

    - `id: optional string`

      Unique identifier for the activity e.g. 'activity_abcd1234'

    - `created_at: optional string`

      When this activity occurred.

      format: date-time

    - `organization_id: optional string or null`

      Organization ID this activity is associated with

    - `organization_uuid: optional string or null`

      Organization UUID where the activity occurred. Null when the activity is not tied to an organization (for example, login and logout events or calls to the Compliance API).

  - `PlatformServiceAccountUpdated object`

    A service account was updated.

    - `type: optional "platform_service_account_updated"`

      default: platform_service_account_updated

    - `actor: APIActor or UserActor or UnauthenticatedUserActor or 9 more`

      - `APIActor object`

        - `type: optional "api_actor"`

          default: api_actor

        - `api_key_id: string`

        - `ip_address: string`

        - `user_agent: string`

      - `UserActor object`

        - `type: optional "user_actor"`

          default: user_actor

        - `email_address: string`

          format: email

        - `ip_address: string`

        - `user_agent: string`

        - `user_id: string`

      - `UnauthenticatedUserActor object`

        - `type: optional "unauthenticated_user_actor"`

          default: unauthenticated_user_actor

        - `ip_address: string`

        - `user_agent: string`

        - `unauthenticated_email_address: optional string or null`

          format: email

      - `AnthropicActor object`

        - `type: optional "anthropic_actor"`

          default: anthropic_actor

        - `email_address: optional string or null`

          format: email

      - `SystemActor object`

        Automated background processing performed by Anthropic systems, acting
        without a user or customer credential.

        - `type: optional "system_actor"`

          default: system_actor

        - `service: optional string or null`

          Name of the automated process that performed the action, when known.

      - `AgentActor object`

        An agent acting under its own identity rather than a user's.

        - `type: optional "agent_actor"`

          default: agent_actor

        - `agent_id: string`

          The agent's ID, such as "cagt_01HX...".

      - `AdminAPIKeyActor object`

        - `type: optional "admin_api_key_actor"`

          default: admin_api_key_actor

        - `admin_api_key_id: string`

        - `ip_address: string`

        - `user_agent: string`

      - `ServiceAccountActor object`

        - `type: optional "service_account_actor"`

          default: service_account_actor

        - `ip_address: string`

        - `service_account_id: string`

        - `user_agent: string`

      - `ScimDirectorySyncActor object`

        - `type: optional "scim_directory_sync_actor"`

          default: scim_directory_sync_actor

        - `directory_id: string`

        - `workos_event_id: string`

        - `idp_connection_type: optional string or null`

      - `FederatedIdentityActor object`

        A federated external workload authenticated via a verified OIDC token.

        Carries the verified issuer, subject, and audience claims from the
        presented JWT.

        - `type: optional "federated_identity_actor"`

          default: federated_identity_actor

        - `issuer: string`

        - `subject: string`

        - `audience: optional array of string`

        - `ip_address: optional string or null`

        - `user_agent: optional string or null`

      - `FederatedActor object`

        An external identity asserted by a trusted provider — a cloud-provider
        gateway or a customer-registered federation issuer — acting without an
        Anthropic-provisioned account or service account.

        - `type: optional "federated_actor"`

          default: federated_actor

        - `provider: Aws or Azure or Gcp or Oidc`

          - `Aws object`

            Asserting party: the AWS account the organization is bound to.

            - `type: optional "aws"`

              default: aws

            - `account_id: string`

            - `signed_principal: string`

              The AWS-signed ARN of the IAM principal that requested the token.

          - `Azure object`

            Asserting party: the Azure subscription the organization is bound to.

            - `type: optional "azure"`

              default: azure

            - `subscription_id: string`

          - `Gcp object`

            Asserting party: the GCP project the organization is bound to.

            - `type: optional "gcp"`

              default: gcp

            - `project_number: string`

          - `Oidc object`

            Asserting party: a customer-registered OIDC federation issuer.

            - `type: optional "oidc"`

              default: oidc

            - `issuer: optional string or null`

              The federation issuer's URL. Null when the presented credential failed verification.

        - `ip_address: optional string or null`

        - `subject: optional string or null`

          The provider's verified identifier for the caller; its form depends on the provider.

        - `user_agent: optional string or null`

      - `AttestedDeviceActor object`

        An attested mobile device authenticated via Apple App Attest.

        - `type: optional "attested_device_actor"`

          default: attested_device_actor

        - `external_client_id: string`

        - `kid_hash: string`

        - `ip_address: optional string or null`

        - `user_agent: optional string or null`

    - `service_account_id: string`

      Tagged ID of the updated service account

    - `id: optional string`

      Unique identifier for the activity e.g. 'activity_abcd1234'

    - `created_at: optional string`

      When this activity occurred.

      format: date-time

    - `organization_id: optional string or null`

      Organization ID this activity is associated with

    - `organization_uuid: optional string or null`

      Organization UUID where the activity occurred. Null when the activity is not tied to an organization (for example, login and logout events or calls to the Compliance API).

    - `updates: optional array of object`

      The field-level changes applied in this update

      - `type: "description" or "organization_role" or "unspecified"`

        The service account field that changed

        - `"description"`

        - `"organization_role"`

        - `"unspecified"`

      - `current_value: string`

        Field value immediately after this change

      - `previous_value: string`

        Field value immediately before this change

  - `PlatformServiceAccountWorkspaceMemberAdded object`

    A service account was added as a member of a workspace.

    - `type: optional "platform_service_account_workspace_member_added"`

      default: platform_service_account_workspace_member_added

    - `actor: APIActor or UserActor or UnauthenticatedUserActor or 9 more`

      - `APIActor object`

        - `type: optional "api_actor"`

          default: api_actor

        - `api_key_id: string`

        - `ip_address: string`

        - `user_agent: string`

      - `UserActor object`

        - `type: optional "user_actor"`

          default: user_actor

        - `email_address: string`

          format: email

        - `ip_address: string`

        - `user_agent: string`

        - `user_id: string`

      - `UnauthenticatedUserActor object`

        - `type: optional "unauthenticated_user_actor"`

          default: unauthenticated_user_actor

        - `ip_address: string`

        - `user_agent: string`

        - `unauthenticated_email_address: optional string or null`

          format: email

      - `AnthropicActor object`

        - `type: optional "anthropic_actor"`

          default: anthropic_actor

        - `email_address: optional string or null`

          format: email

      - `SystemActor object`

        Automated background processing performed by Anthropic systems, acting
        without a user or customer credential.

        - `type: optional "system_actor"`

          default: system_actor

        - `service: optional string or null`

          Name of the automated process that performed the action, when known.

      - `AgentActor object`

        An agent acting under its own identity rather than a user's.

        - `type: optional "agent_actor"`

          default: agent_actor

        - `agent_id: string`

          The agent's ID, such as "cagt_01HX...".

      - `AdminAPIKeyActor object`

        - `type: optional "admin_api_key_actor"`

          default: admin_api_key_actor

        - `admin_api_key_id: string`

        - `ip_address: string`

        - `user_agent: string`

      - `ServiceAccountActor object`

        - `type: optional "service_account_actor"`

          default: service_account_actor

        - `ip_address: string`

        - `service_account_id: string`

        - `user_agent: string`

      - `ScimDirectorySyncActor object`

        - `type: optional "scim_directory_sync_actor"`

          default: scim_directory_sync_actor

        - `directory_id: string`

        - `workos_event_id: string`

        - `idp_connection_type: optional string or null`

      - `FederatedIdentityActor object`

        A federated external workload authenticated via a verified OIDC token.

        Carries the verified issuer, subject, and audience claims from the
        presented JWT.

        - `type: optional "federated_identity_actor"`

          default: federated_identity_actor

        - `issuer: string`

        - `subject: string`

        - `audience: optional array of string`

        - `ip_address: optional string or null`

        - `user_agent: optional string or null`

      - `FederatedActor object`

        An external identity asserted by a trusted provider — a cloud-provider
        gateway or a customer-registered federation issuer — acting without an
        Anthropic-provisioned account or service account.

        - `type: optional "federated_actor"`

          default: federated_actor

        - `provider: Aws or Azure or Gcp or Oidc`

          - `Aws object`

            Asserting party: the AWS account the organization is bound to.

            - `type: optional "aws"`

              default: aws

            - `account_id: string`

            - `signed_principal: string`

              The AWS-signed ARN of the IAM principal that requested the token.

          - `Azure object`

            Asserting party: the Azure subscription the organization is bound to.

            - `type: optional "azure"`

              default: azure

            - `subscription_id: string`

          - `Gcp object`

            Asserting party: the GCP project the organization is bound to.

            - `type: optional "gcp"`

              default: gcp

            - `project_number: string`

          - `Oidc object`

            Asserting party: a customer-registered OIDC federation issuer.

            - `type: optional "oidc"`

              default: oidc

            - `issuer: optional string or null`

              The federation issuer's URL. Null when the presented credential failed verification.

        - `ip_address: optional string or null`

        - `subject: optional string or null`

          The provider's verified identifier for the caller; its form depends on the provider.

        - `user_agent: optional string or null`

      - `AttestedDeviceActor object`

        An attested mobile device authenticated via Apple App Attest.

        - `type: optional "attested_device_actor"`

          default: attested_device_actor

        - `external_client_id: string`

        - `kid_hash: string`

        - `ip_address: optional string or null`

        - `user_agent: optional string or null`

    - `service_account_id: string`

      Tagged ID of the service account

    - `workspace_id: string`

      Tagged ID of the workspace

    - `id: optional string`

      Unique identifier for the activity e.g. 'activity_abcd1234'

    - `created_at: optional string`

      When this activity occurred.

      format: date-time

    - `organization_id: optional string or null`

      Organization ID this activity is associated with

    - `organization_uuid: optional string or null`

      Organization UUID where the activity occurred. Null when the activity is not tied to an organization (for example, login and logout events or calls to the Compliance API).

    - `workspace_role: optional string or null`

      Role the service account was given in the workspace, for example workspace_developer.

  - `PlatformServiceAccountWorkspaceMemberRemoved object`

    A service account was removed from a workspace.

    - `type: optional "platform_service_account_workspace_member_removed"`

      default: platform_service_account_workspace_member_removed

    - `actor: APIActor or UserActor or UnauthenticatedUserActor or 9 more`

      - `APIActor object`

        - `type: optional "api_actor"`

          default: api_actor

        - `api_key_id: string`

        - `ip_address: string`

        - `user_agent: string`

      - `UserActor object`

        - `type: optional "user_actor"`

          default: user_actor

        - `email_address: string`

          format: email

        - `ip_address: string`

        - `user_agent: string`

        - `user_id: string`

      - `UnauthenticatedUserActor object`

        - `type: optional "unauthenticated_user_actor"`

          default: unauthenticated_user_actor

        - `ip_address: string`

        - `user_agent: string`

        - `unauthenticated_email_address: optional string or null`

          format: email

      - `AnthropicActor object`

        - `type: optional "anthropic_actor"`

          default: anthropic_actor

        - `email_address: optional string or null`

          format: email

      - `SystemActor object`

        Automated background processing performed by Anthropic systems, acting
        without a user or customer credential.

        - `type: optional "system_actor"`

          default: system_actor

        - `service: optional string or null`

          Name of the automated process that performed the action, when known.

      - `AgentActor object`

        An agent acting under its own identity rather than a user's.

        - `type: optional "agent_actor"`

          default: agent_actor

        - `agent_id: string`

          The agent's ID, such as "cagt_01HX...".

      - `AdminAPIKeyActor object`

        - `type: optional "admin_api_key_actor"`

          default: admin_api_key_actor

        - `admin_api_key_id: string`

        - `ip_address: string`

        - `user_agent: string`

      - `ServiceAccountActor object`

        - `type: optional "service_account_actor"`

          default: service_account_actor

        - `ip_address: string`

        - `service_account_id: string`

        - `user_agent: string`

      - `ScimDirectorySyncActor object`

        - `type: optional "scim_directory_sync_actor"`

          default: scim_directory_sync_actor

        - `directory_id: string`

        - `workos_event_id: string`

        - `idp_connection_type: optional string or null`

      - `FederatedIdentityActor object`

        A federated external workload authenticated via a verified OIDC token.

        Carries the verified issuer, subject, and audience claims from the
        presented JWT.

        - `type: optional "federated_identity_actor"`

          default: federated_identity_actor

        - `issuer: string`

        - `subject: string`

        - `audience: optional array of string`

        - `ip_address: optional string or null`

        - `user_agent: optional string or null`

      - `FederatedActor object`

        An external identity asserted by a trusted provider — a cloud-provider
        gateway or a customer-registered federation issuer — acting without an
        Anthropic-provisioned account or service account.

        - `type: optional "federated_actor"`

          default: federated_actor

        - `provider: Aws or Azure or Gcp or Oidc`

          - `Aws object`

            Asserting party: the AWS account the organization is bound to.

            - `type: optional "aws"`

              default: aws

            - `account_id: string`

            - `signed_principal: string`

              The AWS-signed ARN of the IAM principal that requested the token.

          - `Azure object`

            Asserting party: the Azure subscription the organization is bound to.

            - `type: optional "azure"`

              default: azure

            - `subscription_id: string`

          - `Gcp object`

            Asserting party: the GCP project the organization is bound to.

            - `type: optional "gcp"`

              default: gcp

            - `project_number: string`

          - `Oidc object`

            Asserting party: a customer-registered OIDC federation issuer.

            - `type: optional "oidc"`

              default: oidc

            - `issuer: optional string or null`

              The federation issuer's URL. Null when the presented credential failed verification.

        - `ip_address: optional string or null`

        - `subject: optional string or null`

          The provider's verified identifier for the caller; its form depends on the provider.

        - `user_agent: optional string or null`

      - `AttestedDeviceActor object`

        An attested mobile device authenticated via Apple App Attest.

        - `type: optional "attested_device_actor"`

          default: attested_device_actor

        - `external_client_id: string`

        - `kid_hash: string`

        - `ip_address: optional string or null`

        - `user_agent: optional string or null`

    - `service_account_id: string`

      Tagged ID of the service account

    - `workspace_id: string`

      Tagged ID of the workspace

    - `id: optional string`

      Unique identifier for the activity e.g. 'activity_abcd1234'

    - `created_at: optional string`

      When this activity occurred.

      format: date-time

    - `organization_id: optional string or null`

      Organization ID this activity is associated with

    - `organization_uuid: optional string or null`

      Organization UUID where the activity occurred. Null when the activity is not tied to an organization (for example, login and logout events or calls to the Compliance API).

  - `PlatformServiceAccountWorkspaceMemberUpdated object`

    A service account's workspace membership role was updated.

    - `type: optional "platform_service_account_workspace_member_updated"`

      default: platform_service_account_workspace_member_updated

    - `actor: APIActor or UserActor or UnauthenticatedUserActor or 9 more`

      - `APIActor object`

        - `type: optional "api_actor"`

          default: api_actor

        - `api_key_id: string`

        - `ip_address: string`

        - `user_agent: string`

      - `UserActor object`

        - `type: optional "user_actor"`

          default: user_actor

        - `email_address: string`

          format: email

        - `ip_address: string`

        - `user_agent: string`

        - `user_id: string`

      - `UnauthenticatedUserActor object`

        - `type: optional "unauthenticated_user_actor"`

          default: unauthenticated_user_actor

        - `ip_address: string`

        - `user_agent: string`

        - `unauthenticated_email_address: optional string or null`

          format: email

      - `AnthropicActor object`

        - `type: optional "anthropic_actor"`

          default: anthropic_actor

        - `email_address: optional string or null`

          format: email

      - `SystemActor object`

        Automated background processing performed by Anthropic systems, acting
        without a user or customer credential.

        - `type: optional "system_actor"`

          default: system_actor

        - `service: optional string or null`

          Name of the automated process that performed the action, when known.

      - `AgentActor object`

        An agent acting under its own identity rather than a user's.

        - `type: optional "agent_actor"`

          default: agent_actor

        - `agent_id: string`

          The agent's ID, such as "cagt_01HX...".

      - `AdminAPIKeyActor object`

        - `type: optional "admin_api_key_actor"`

          default: admin_api_key_actor

        - `admin_api_key_id: string`

        - `ip_address: string`

        - `user_agent: string`

      - `ServiceAccountActor object`

        - `type: optional "service_account_actor"`

          default: service_account_actor

        - `ip_address: string`

        - `service_account_id: string`

        - `user_agent: string`

      - `ScimDirectorySyncActor object`

        - `type: optional "scim_directory_sync_actor"`

          default: scim_directory_sync_actor

        - `directory_id: string`

        - `workos_event_id: string`

        - `idp_connection_type: optional string or null`

      - `FederatedIdentityActor object`

        A federated external workload authenticated via a verified OIDC token.

        Carries the verified issuer, subject, and audience claims from the
        presented JWT.

        - `type: optional "federated_identity_actor"`

          default: federated_identity_actor

        - `issuer: string`

        - `subject: string`

        - `audience: optional array of string`

        - `ip_address: optional string or null`

        - `user_agent: optional string or null`

      - `FederatedActor object`

        An external identity asserted by a trusted provider — a cloud-provider
        gateway or a customer-registered federation issuer — acting without an
        Anthropic-provisioned account or service account.

        - `type: optional "federated_actor"`

          default: federated_actor

        - `provider: Aws or Azure or Gcp or Oidc`

          - `Aws object`

            Asserting party: the AWS account the organization is bound to.

            - `type: optional "aws"`

              default: aws

            - `account_id: string`

            - `signed_principal: string`

              The AWS-signed ARN of the IAM principal that requested the token.

          - `Azure object`

            Asserting party: the Azure subscription the organization is bound to.

            - `type: optional "azure"`

              default: azure

            - `subscription_id: string`

          - `Gcp object`

            Asserting party: the GCP project the organization is bound to.

            - `type: optional "gcp"`

              default: gcp

            - `project_number: string`

          - `Oidc object`

            Asserting party: a customer-registered OIDC federation issuer.

            - `type: optional "oidc"`

              default: oidc

            - `issuer: optional string or null`

              The federation issuer's URL. Null when the presented credential failed verification.

        - `ip_address: optional string or null`

        - `subject: optional string or null`

          The provider's verified identifier for the caller; its form depends on the provider.

        - `user_agent: optional string or null`

      - `AttestedDeviceActor object`

        An attested mobile device authenticated via Apple App Attest.

        - `type: optional "attested_device_actor"`

          default: attested_device_actor

        - `external_client_id: string`

        - `kid_hash: string`

        - `ip_address: optional string or null`

        - `user_agent: optional string or null`

    - `service_account_id: string`

      Tagged ID of the service account

    - `workspace_id: string`

      Tagged ID of the workspace

    - `id: optional string`

      Unique identifier for the activity e.g. 'activity_abcd1234'

    - `created_at: optional string`

      When this activity occurred.

      format: date-time

    - `organization_id: optional string or null`

      Organization ID this activity is associated with

    - `organization_uuid: optional string or null`

      Organization UUID where the activity occurred. Null when the activity is not tied to an organization (for example, login and logout events or calls to the Compliance API).

    - `updates: optional array of object`

      The field-level changes applied in this update

      - `type: "unspecified" or "workspace_role"`

        The service account's workspace membership field that changed

        - `"unspecified"`

        - `"workspace_role"`

      - `current_value: string`

        Field value immediately after this change

      - `previous_value: string`

        Field value immediately before this change

  - `PlatformSigningKeyCreated object`

    Activity logged when a new request-signing key is registered for the org.

    - `type: optional "platform_signing_key_created"`

      default: platform_signing_key_created

    - `actor: APIActor or UserActor or UnauthenticatedUserActor or 9 more`

      - `APIActor object`

        - `type: optional "api_actor"`

          default: api_actor

        - `api_key_id: string`

        - `ip_address: string`

        - `user_agent: string`

      - `UserActor object`

        - `type: optional "user_actor"`

          default: user_actor

        - `email_address: string`

          format: email

        - `ip_address: string`

        - `user_agent: string`

        - `user_id: string`

      - `UnauthenticatedUserActor object`

        - `type: optional "unauthenticated_user_actor"`

          default: unauthenticated_user_actor

        - `ip_address: string`

        - `user_agent: string`

        - `unauthenticated_email_address: optional string or null`

          format: email

      - `AnthropicActor object`

        - `type: optional "anthropic_actor"`

          default: anthropic_actor

        - `email_address: optional string or null`

          format: email

      - `SystemActor object`

        Automated background processing performed by Anthropic systems, acting
        without a user or customer credential.

        - `type: optional "system_actor"`

          default: system_actor

        - `service: optional string or null`

          Name of the automated process that performed the action, when known.

      - `AgentActor object`

        An agent acting under its own identity rather than a user's.

        - `type: optional "agent_actor"`

          default: agent_actor

        - `agent_id: string`

          The agent's ID, such as "cagt_01HX...".

      - `AdminAPIKeyActor object`

        - `type: optional "admin_api_key_actor"`

          default: admin_api_key_actor

        - `admin_api_key_id: string`

        - `ip_address: string`

        - `user_agent: string`

      - `ServiceAccountActor object`

        - `type: optional "service_account_actor"`

          default: service_account_actor

        - `ip_address: string`

        - `service_account_id: string`

        - `user_agent: string`

      - `ScimDirectorySyncActor object`

        - `type: optional "scim_directory_sync_actor"`

          default: scim_directory_sync_actor

        - `directory_id: string`

        - `workos_event_id: string`

        - `idp_connection_type: optional string or null`

      - `FederatedIdentityActor object`

        A federated external workload authenticated via a verified OIDC token.

        Carries the verified issuer, subject, and audience claims from the
        presented JWT.

        - `type: optional "federated_identity_actor"`

          default: federated_identity_actor

        - `issuer: string`

        - `subject: string`

        - `audience: optional array of string`

        - `ip_address: optional string or null`

        - `user_agent: optional string or null`

      - `FederatedActor object`

        An external identity asserted by a trusted provider — a cloud-provider
        gateway or a customer-registered federation issuer — acting without an
        Anthropic-provisioned account or service account.

        - `type: optional "federated_actor"`

          default: federated_actor

        - `provider: Aws or Azure or Gcp or Oidc`

          - `Aws object`

            Asserting party: the AWS account the organization is bound to.

            - `type: optional "aws"`

              default: aws

            - `account_id: string`

            - `signed_principal: string`

              The AWS-signed ARN of the IAM principal that requested the token.

          - `Azure object`

            Asserting party: the Azure subscription the organization is bound to.

            - `type: optional "azure"`

              default: azure

            - `subscription_id: string`

          - `Gcp object`

            Asserting party: the GCP project the organization is bound to.

            - `type: optional "gcp"`

              default: gcp

            - `project_number: string`

          - `Oidc object`

            Asserting party: a customer-registered OIDC federation issuer.

            - `type: optional "oidc"`

              default: oidc

            - `issuer: optional string or null`

              The federation issuer's URL. Null when the presented credential failed verification.

        - `ip_address: optional string or null`

        - `subject: optional string or null`

          The provider's verified identifier for the caller; its form depends on the provider.

        - `user_agent: optional string or null`

      - `AttestedDeviceActor object`

        An attested mobile device authenticated via Apple App Attest.

        - `type: optional "attested_device_actor"`

          default: attested_device_actor

        - `external_client_id: string`

        - `kid_hash: string`

        - `ip_address: optional string or null`

        - `user_agent: optional string or null`

    - `algorithm: string`

      The signing algorithm (e.g. ecdsa-p256-sha256)

    - `key_backing_type: string`

      The backing type of the key (IN_MEMORY or CLOUD_KMS)

    - `signing_key_id: string`

      The tagged ID of the created signing key

    - `status: string`

      The initial status of the key (ACTIVE or PENDING)

    - `id: optional string`

      Unique identifier for the activity e.g. 'activity_abcd1234'

    - `created_at: optional string`

      When this activity occurred.

      format: date-time

    - `organization_id: optional string or null`

      Organization ID this activity is associated with

    - `organization_uuid: optional string or null`

      Organization UUID where the activity occurred. Null when the activity is not tied to an organization (for example, login and logout events or calls to the Compliance API).

  - `PlatformSigningKeyDeleted object`

    Activity logged when a signing key is permanently deleted.

    - `type: optional "platform_signing_key_deleted"`

      default: platform_signing_key_deleted

    - `actor: APIActor or UserActor or UnauthenticatedUserActor or 9 more`

      - `APIActor object`

        - `type: optional "api_actor"`

          default: api_actor

        - `api_key_id: string`

        - `ip_address: string`

        - `user_agent: string`

      - `UserActor object`

        - `type: optional "user_actor"`

          default: user_actor

        - `email_address: string`

          format: email

        - `ip_address: string`

        - `user_agent: string`

        - `user_id: string`

      - `UnauthenticatedUserActor object`

        - `type: optional "unauthenticated_user_actor"`

          default: unauthenticated_user_actor

        - `ip_address: string`

        - `user_agent: string`

        - `unauthenticated_email_address: optional string or null`

          format: email

      - `AnthropicActor object`

        - `type: optional "anthropic_actor"`

          default: anthropic_actor

        - `email_address: optional string or null`

          format: email

      - `SystemActor object`

        Automated background processing performed by Anthropic systems, acting
        without a user or customer credential.

        - `type: optional "system_actor"`

          default: system_actor

        - `service: optional string or null`

          Name of the automated process that performed the action, when known.

      - `AgentActor object`

        An agent acting under its own identity rather than a user's.

        - `type: optional "agent_actor"`

          default: agent_actor

        - `agent_id: string`

          The agent's ID, such as "cagt_01HX...".

      - `AdminAPIKeyActor object`

        - `type: optional "admin_api_key_actor"`

          default: admin_api_key_actor

        - `admin_api_key_id: string`

        - `ip_address: string`

        - `user_agent: string`

      - `ServiceAccountActor object`

        - `type: optional "service_account_actor"`

          default: service_account_actor

        - `ip_address: string`

        - `service_account_id: string`

        - `user_agent: string`

      - `ScimDirectorySyncActor object`

        - `type: optional "scim_directory_sync_actor"`

          default: scim_directory_sync_actor

        - `directory_id: string`

        - `workos_event_id: string`

        - `idp_connection_type: optional string or null`

      - `FederatedIdentityActor object`

        A federated external workload authenticated via a verified OIDC token.

        Carries the verified issuer, subject, and audience claims from the
        presented JWT.

        - `type: optional "federated_identity_actor"`

          default: federated_identity_actor

        - `issuer: string`

        - `subject: string`

        - `audience: optional array of string`

        - `ip_address: optional string or null`

        - `user_agent: optional string or null`

      - `FederatedActor object`

        An external identity asserted by a trusted provider — a cloud-provider
        gateway or a customer-registered federation issuer — acting without an
        Anthropic-provisioned account or service account.

        - `type: optional "federated_actor"`

          default: federated_actor

        - `provider: Aws or Azure or Gcp or Oidc`

          - `Aws object`

            Asserting party: the AWS account the organization is bound to.

            - `type: optional "aws"`

              default: aws

            - `account_id: string`

            - `signed_principal: string`

              The AWS-signed ARN of the IAM principal that requested the token.

          - `Azure object`

            Asserting party: the Azure subscription the organization is bound to.

            - `type: optional "azure"`

              default: azure

            - `subscription_id: string`

          - `Gcp object`

            Asserting party: the GCP project the organization is bound to.

            - `type: optional "gcp"`

              default: gcp

            - `project_number: string`

          - `Oidc object`

            Asserting party: a customer-registered OIDC federation issuer.

            - `type: optional "oidc"`

              default: oidc

            - `issuer: optional string or null`

              The federation issuer's URL. Null when the presented credential failed verification.

        - `ip_address: optional string or null`

        - `subject: optional string or null`

          The provider's verified identifier for the caller; its form depends on the provider.

        - `user_agent: optional string or null`

      - `AttestedDeviceActor object`

        An attested mobile device authenticated via Apple App Attest.

        - `type: optional "attested_device_actor"`

          default: attested_device_actor

        - `external_client_id: string`

        - `kid_hash: string`

        - `ip_address: optional string or null`

        - `user_agent: optional string or null`

    - `algorithm: string`

      The algorithm of the deleted key

    - `key_backing_type: string`

      The backing type of the deleted key (IN_MEMORY or CLOUD_KMS)

    - `key_name: string`

      The name of the deleted key

    - `signing_key_id: string`

      The tagged ID of the deleted signing key

    - `id: optional string`

      Unique identifier for the activity e.g. 'activity_abcd1234'

    - `created_at: optional string`

      When this activity occurred.

      format: date-time

    - `organization_id: optional string or null`

      Organization ID this activity is associated with

    - `organization_uuid: optional string or null`

      Organization UUID where the activity occurred. Null when the activity is not tied to an organization (for example, login and logout events or calls to the Compliance API).

  - `PlatformSigningKeyRotated object`

    Activity logged when an in-memory signing key is rotated.

    - `type: optional "platform_signing_key_rotated"`

      default: platform_signing_key_rotated

    - `actor: APIActor or UserActor or UnauthenticatedUserActor or 9 more`

      - `APIActor object`

        - `type: optional "api_actor"`

          default: api_actor

        - `api_key_id: string`

        - `ip_address: string`

        - `user_agent: string`

      - `UserActor object`

        - `type: optional "user_actor"`

          default: user_actor

        - `email_address: string`

          format: email

        - `ip_address: string`

        - `user_agent: string`

        - `user_id: string`

      - `UnauthenticatedUserActor object`

        - `type: optional "unauthenticated_user_actor"`

          default: unauthenticated_user_actor

        - `ip_address: string`

        - `user_agent: string`

        - `unauthenticated_email_address: optional string or null`

          format: email

      - `AnthropicActor object`

        - `type: optional "anthropic_actor"`

          default: anthropic_actor

        - `email_address: optional string or null`

          format: email

      - `SystemActor object`

        Automated background processing performed by Anthropic systems, acting
        without a user or customer credential.

        - `type: optional "system_actor"`

          default: system_actor

        - `service: optional string or null`

          Name of the automated process that performed the action, when known.

      - `AgentActor object`

        An agent acting under its own identity rather than a user's.

        - `type: optional "agent_actor"`

          default: agent_actor

        - `agent_id: string`

          The agent's ID, such as "cagt_01HX...".

      - `AdminAPIKeyActor object`

        - `type: optional "admin_api_key_actor"`

          default: admin_api_key_actor

        - `admin_api_key_id: string`

        - `ip_address: string`

        - `user_agent: string`

      - `ServiceAccountActor object`

        - `type: optional "service_account_actor"`

          default: service_account_actor

        - `ip_address: string`

        - `service_account_id: string`

        - `user_agent: string`

      - `ScimDirectorySyncActor object`

        - `type: optional "scim_directory_sync_actor"`

          default: scim_directory_sync_actor

        - `directory_id: string`

        - `workos_event_id: string`

        - `idp_connection_type: optional string or null`

      - `FederatedIdentityActor object`

        A federated external workload authenticated via a verified OIDC token.

        Carries the verified issuer, subject, and audience claims from the
        presented JWT.

        - `type: optional "federated_identity_actor"`

          default: federated_identity_actor

        - `issuer: string`

        - `subject: string`

        - `audience: optional array of string`

        - `ip_address: optional string or null`

        - `user_agent: optional string or null`

      - `FederatedActor object`

        An external identity asserted by a trusted provider — a cloud-provider
        gateway or a customer-registered federation issuer — acting without an
        Anthropic-provisioned account or service account.

        - `type: optional "federated_actor"`

          default: federated_actor

        - `provider: Aws or Azure or Gcp or Oidc`

          - `Aws object`

            Asserting party: the AWS account the organization is bound to.

            - `type: optional "aws"`

              default: aws

            - `account_id: string`

            - `signed_principal: string`

              The AWS-signed ARN of the IAM principal that requested the token.

          - `Azure object`

            Asserting party: the Azure subscription the organization is bound to.

            - `type: optional "azure"`

              default: azure

            - `subscription_id: string`

          - `Gcp object`

            Asserting party: the GCP project the organization is bound to.

            - `type: optional "gcp"`

              default: gcp

            - `project_number: string`

          - `Oidc object`

            Asserting party: a customer-registered OIDC federation issuer.

            - `type: optional "oidc"`

              default: oidc

            - `issuer: optional string or null`

              The federation issuer's URL. Null when the presented credential failed verification.

        - `ip_address: optional string or null`

        - `subject: optional string or null`

          The provider's verified identifier for the caller; its form depends on the provider.

        - `user_agent: optional string or null`

      - `AttestedDeviceActor object`

        An attested mobile device authenticated via Apple App Attest.

        - `type: optional "attested_device_actor"`

          default: attested_device_actor

        - `external_client_id: string`

        - `kid_hash: string`

        - `ip_address: optional string or null`

        - `user_agent: optional string or null`

    - `algorithm: string`

      The algorithm of the new key

    - `key_group_identifier: string`

      The key group identifier linking old and new keys

    - `new_signing_key_id: string`

      The tagged ID of the newly created key

    - `old_signing_key_id: string`

      The tagged ID of the expired old key

    - `id: optional string`

      Unique identifier for the activity e.g. 'activity_abcd1234'

    - `created_at: optional string`

      When this activity occurred.

      format: date-time

    - `organization_id: optional string or null`

      Organization ID this activity is associated with

    - `organization_uuid: optional string or null`

      Organization UUID where the activity occurred. Null when the activity is not tied to an organization (for example, login and logout events or calls to the Compliance API).

  - `PlatformSkillVersionContentDownloaded object`

    The content of a skill version was downloaded through the Skills API.

    - `type: optional "platform_skill_version_content_downloaded"`

      default: platform_skill_version_content_downloaded

    - `actor: APIActor or UserActor or UnauthenticatedUserActor or 9 more`

      - `APIActor object`

        - `type: optional "api_actor"`

          default: api_actor

        - `api_key_id: string`

        - `ip_address: string`

        - `user_agent: string`

      - `UserActor object`

        - `type: optional "user_actor"`

          default: user_actor

        - `email_address: string`

          format: email

        - `ip_address: string`

        - `user_agent: string`

        - `user_id: string`

      - `UnauthenticatedUserActor object`

        - `type: optional "unauthenticated_user_actor"`

          default: unauthenticated_user_actor

        - `ip_address: string`

        - `user_agent: string`

        - `unauthenticated_email_address: optional string or null`

          format: email

      - `AnthropicActor object`

        - `type: optional "anthropic_actor"`

          default: anthropic_actor

        - `email_address: optional string or null`

          format: email

      - `SystemActor object`

        Automated background processing performed by Anthropic systems, acting
        without a user or customer credential.

        - `type: optional "system_actor"`

          default: system_actor

        - `service: optional string or null`

          Name of the automated process that performed the action, when known.

      - `AgentActor object`

        An agent acting under its own identity rather than a user's.

        - `type: optional "agent_actor"`

          default: agent_actor

        - `agent_id: string`

          The agent's ID, such as "cagt_01HX...".

      - `AdminAPIKeyActor object`

        - `type: optional "admin_api_key_actor"`

          default: admin_api_key_actor

        - `admin_api_key_id: string`

        - `ip_address: string`

        - `user_agent: string`

      - `ServiceAccountActor object`

        - `type: optional "service_account_actor"`

          default: service_account_actor

        - `ip_address: string`

        - `service_account_id: string`

        - `user_agent: string`

      - `ScimDirectorySyncActor object`

        - `type: optional "scim_directory_sync_actor"`

          default: scim_directory_sync_actor

        - `directory_id: string`

        - `workos_event_id: string`

        - `idp_connection_type: optional string or null`

      - `FederatedIdentityActor object`

        A federated external workload authenticated via a verified OIDC token.

        Carries the verified issuer, subject, and audience claims from the
        presented JWT.

        - `type: optional "federated_identity_actor"`

          default: federated_identity_actor

        - `issuer: string`

        - `subject: string`

        - `audience: optional array of string`

        - `ip_address: optional string or null`

        - `user_agent: optional string or null`

      - `FederatedActor object`

        An external identity asserted by a trusted provider — a cloud-provider
        gateway or a customer-registered federation issuer — acting without an
        Anthropic-provisioned account or service account.

        - `type: optional "federated_actor"`

          default: federated_actor

        - `provider: Aws or Azure or Gcp or Oidc`

          - `Aws object`

            Asserting party: the AWS account the organization is bound to.

            - `type: optional "aws"`

              default: aws

            - `account_id: string`

            - `signed_principal: string`

              The AWS-signed ARN of the IAM principal that requested the token.

          - `Azure object`

            Asserting party: the Azure subscription the organization is bound to.

            - `type: optional "azure"`

              default: azure

            - `subscription_id: string`

          - `Gcp object`

            Asserting party: the GCP project the organization is bound to.

            - `type: optional "gcp"`

              default: gcp

            - `project_number: string`

          - `Oidc object`

            Asserting party: a customer-registered OIDC federation issuer.

            - `type: optional "oidc"`

              default: oidc

            - `issuer: optional string or null`

              The federation issuer's URL. Null when the presented credential failed verification.

        - `ip_address: optional string or null`

        - `subject: optional string or null`

          The provider's verified identifier for the caller; its form depends on the provider.

        - `user_agent: optional string or null`

      - `AttestedDeviceActor object`

        An attested mobile device authenticated via Apple App Attest.

        - `type: optional "attested_device_actor"`

          default: attested_device_actor

        - `external_client_id: string`

        - `kid_hash: string`

        - `ip_address: optional string or null`

        - `user_agent: optional string or null`

    - `skill_id: string`

      The tagged ID of the skill

    - `version: string`

      The version of the skill whose content was downloaded

    - `id: optional string`

      Unique identifier for the activity e.g. 'activity_abcd1234'

    - `created_at: optional string`

      When this activity occurred.

      format: date-time

    - `organization_id: optional string or null`

      Organization ID this activity is associated with

    - `organization_uuid: optional string or null`

      Organization UUID where the activity occurred. Null when the activity is not tied to an organization (for example, login and logout events or calls to the Compliance API).

  - `PlatformSkillVersionCreated object`

    Activity logged when a skill version is created via POST /v1/skills/{skill_id}/versions.

    - `type: optional "platform_skill_version_created"`

      default: platform_skill_version_created

    - `actor: APIActor or UserActor or UnauthenticatedUserActor or 9 more`

      - `APIActor object`

        - `type: optional "api_actor"`

          default: api_actor

        - `api_key_id: string`

        - `ip_address: string`

        - `user_agent: string`

      - `UserActor object`

        - `type: optional "user_actor"`

          default: user_actor

        - `email_address: string`

          format: email

        - `ip_address: string`

        - `user_agent: string`

        - `user_id: string`

      - `UnauthenticatedUserActor object`

        - `type: optional "unauthenticated_user_actor"`

          default: unauthenticated_user_actor

        - `ip_address: string`

        - `user_agent: string`

        - `unauthenticated_email_address: optional string or null`

          format: email

      - `AnthropicActor object`

        - `type: optional "anthropic_actor"`

          default: anthropic_actor

        - `email_address: optional string or null`

          format: email

      - `SystemActor object`

        Automated background processing performed by Anthropic systems, acting
        without a user or customer credential.

        - `type: optional "system_actor"`

          default: system_actor

        - `service: optional string or null`

          Name of the automated process that performed the action, when known.

      - `AgentActor object`

        An agent acting under its own identity rather than a user's.

        - `type: optional "agent_actor"`

          default: agent_actor

        - `agent_id: string`

          The agent's ID, such as "cagt_01HX...".

      - `AdminAPIKeyActor object`

        - `type: optional "admin_api_key_actor"`

          default: admin_api_key_actor

        - `admin_api_key_id: string`

        - `ip_address: string`

        - `user_agent: string`

      - `ServiceAccountActor object`

        - `type: optional "service_account_actor"`

          default: service_account_actor

        - `ip_address: string`

        - `service_account_id: string`

        - `user_agent: string`

      - `ScimDirectorySyncActor object`

        - `type: optional "scim_directory_sync_actor"`

          default: scim_directory_sync_actor

        - `directory_id: string`

        - `workos_event_id: string`

        - `idp_connection_type: optional string or null`

      - `FederatedIdentityActor object`

        A federated external workload authenticated via a verified OIDC token.

        Carries the verified issuer, subject, and audience claims from the
        presented JWT.

        - `type: optional "federated_identity_actor"`

          default: federated_identity_actor

        - `issuer: string`

        - `subject: string`

        - `audience: optional array of string`

        - `ip_address: optional string or null`

        - `user_agent: optional string or null`

      - `FederatedActor object`

        An external identity asserted by a trusted provider — a cloud-provider
        gateway or a customer-registered federation issuer — acting without an
        Anthropic-provisioned account or service account.

        - `type: optional "federated_actor"`

          default: federated_actor

        - `provider: Aws or Azure or Gcp or Oidc`

          - `Aws object`

            Asserting party: the AWS account the organization is bound to.

            - `type: optional "aws"`

              default: aws

            - `account_id: string`

            - `signed_principal: string`

              The AWS-signed ARN of the IAM principal that requested the token.

          - `Azure object`

            Asserting party: the Azure subscription the organization is bound to.

            - `type: optional "azure"`

              default: azure

            - `subscription_id: string`

          - `Gcp object`

            Asserting party: the GCP project the organization is bound to.

            - `type: optional "gcp"`

              default: gcp

            - `project_number: string`

          - `Oidc object`

            Asserting party: a customer-registered OIDC federation issuer.

            - `type: optional "oidc"`

              default: oidc

            - `issuer: optional string or null`

              The federation issuer's URL. Null when the presented credential failed verification.

        - `ip_address: optional string or null`

        - `subject: optional string or null`

          The provider's verified identifier for the caller; its form depends on the provider.

        - `user_agent: optional string or null`

      - `AttestedDeviceActor object`

        An attested mobile device authenticated via Apple App Attest.

        - `type: optional "attested_device_actor"`

          default: attested_device_actor

        - `external_client_id: string`

        - `kid_hash: string`

        - `ip_address: optional string or null`

        - `user_agent: optional string or null`

    - `skill_id: string`

      The tagged ID of the skill

    - `version: string`

      The version number of the created version

    - `id: optional string`

      Unique identifier for the activity e.g. 'activity_abcd1234'

    - `created_at: optional string`

      When this activity occurred.

      format: date-time

    - `organization_id: optional string or null`

      Organization ID this activity is associated with

    - `organization_uuid: optional string or null`

      Organization UUID where the activity occurred. Null when the activity is not tied to an organization (for example, login and logout events or calls to the Compliance API).

  - `PlatformSkillVersionDeleted object`

    Activity logged when a skill version is deleted via DELETE /v1/skills/{skill_id}/versions/{version}.

    - `type: optional "platform_skill_version_deleted"`

      default: platform_skill_version_deleted

    - `actor: APIActor or UserActor or UnauthenticatedUserActor or 9 more`

      - `APIActor object`

        - `type: optional "api_actor"`

          default: api_actor

        - `api_key_id: string`

        - `ip_address: string`

        - `user_agent: string`

      - `UserActor object`

        - `type: optional "user_actor"`

          default: user_actor

        - `email_address: string`

          format: email

        - `ip_address: string`

        - `user_agent: string`

        - `user_id: string`

      - `UnauthenticatedUserActor object`

        - `type: optional "unauthenticated_user_actor"`

          default: unauthenticated_user_actor

        - `ip_address: string`

        - `user_agent: string`

        - `unauthenticated_email_address: optional string or null`

          format: email

      - `AnthropicActor object`

        - `type: optional "anthropic_actor"`

          default: anthropic_actor

        - `email_address: optional string or null`

          format: email

      - `SystemActor object`

        Automated background processing performed by Anthropic systems, acting
        without a user or customer credential.

        - `type: optional "system_actor"`

          default: system_actor

        - `service: optional string or null`

          Name of the automated process that performed the action, when known.

      - `AgentActor object`

        An agent acting under its own identity rather than a user's.

        - `type: optional "agent_actor"`

          default: agent_actor

        - `agent_id: string`

          The agent's ID, such as "cagt_01HX...".

      - `AdminAPIKeyActor object`

        - `type: optional "admin_api_key_actor"`

          default: admin_api_key_actor

        - `admin_api_key_id: string`

        - `ip_address: string`

        - `user_agent: string`

      - `ServiceAccountActor object`

        - `type: optional "service_account_actor"`

          default: service_account_actor

        - `ip_address: string`

        - `service_account_id: string`

        - `user_agent: string`

      - `ScimDirectorySyncActor object`

        - `type: optional "scim_directory_sync_actor"`

          default: scim_directory_sync_actor

        - `directory_id: string`

        - `workos_event_id: string`

        - `idp_connection_type: optional string or null`

      - `FederatedIdentityActor object`

        A federated external workload authenticated via a verified OIDC token.

        Carries the verified issuer, subject, and audience claims from the
        presented JWT.

        - `type: optional "federated_identity_actor"`

          default: federated_identity_actor

        - `issuer: string`

        - `subject: string`

        - `audience: optional array of string`

        - `ip_address: optional string or null`

        - `user_agent: optional string or null`

      - `FederatedActor object`

        An external identity asserted by a trusted provider — a cloud-provider
        gateway or a customer-registered federation issuer — acting without an
        Anthropic-provisioned account or service account.

        - `type: optional "federated_actor"`

          default: federated_actor

        - `provider: Aws or Azure or Gcp or Oidc`

          - `Aws object`

            Asserting party: the AWS account the organization is bound to.

            - `type: optional "aws"`

              default: aws

            - `account_id: string`

            - `signed_principal: string`

              The AWS-signed ARN of the IAM principal that requested the token.

          - `Azure object`

            Asserting party: the Azure subscription the organization is bound to.

            - `type: optional "azure"`

              default: azure

            - `subscription_id: string`

          - `Gcp object`

            Asserting party: the GCP project the organization is bound to.

            - `type: optional "gcp"`

              default: gcp

            - `project_number: string`

          - `Oidc object`

            Asserting party: a customer-registered OIDC federation issuer.

            - `type: optional "oidc"`

              default: oidc

            - `issuer: optional string or null`

              The federation issuer's URL. Null when the presented credential failed verification.

        - `ip_address: optional string or null`

        - `subject: optional string or null`

          The provider's verified identifier for the caller; its form depends on the provider.

        - `user_agent: optional string or null`

      - `AttestedDeviceActor object`

        An attested mobile device authenticated via Apple App Attest.

        - `type: optional "attested_device_actor"`

          default: attested_device_actor

        - `external_client_id: string`

        - `kid_hash: string`

        - `ip_address: optional string or null`

        - `user_agent: optional string or null`

    - `skill_id: string`

      The tagged ID of the skill

    - `version: string`

      The version number of the deleted version

    - `id: optional string`

      Unique identifier for the activity e.g. 'activity_abcd1234'

    - `created_at: optional string`

      When this activity occurred.

      format: date-time

    - `organization_id: optional string or null`

      Organization ID this activity is associated with

    - `organization_uuid: optional string or null`

      Organization UUID where the activity occurred. Null when the activity is not tied to an organization (for example, login and logout events or calls to the Compliance API).

  - `PlatformSpendLimitAlertEmailsUpdated object`

    Spend limit alert email addresses and role targets were updated for an org.

    - `type: optional "platform_spend_limit_alert_emails_updated"`

      default: platform_spend_limit_alert_emails_updated

    - `actor: APIActor or UserActor or UnauthenticatedUserActor or 9 more`

      - `APIActor object`

        - `type: optional "api_actor"`

          default: api_actor

        - `api_key_id: string`

        - `ip_address: string`

        - `user_agent: string`

      - `UserActor object`

        - `type: optional "user_actor"`

          default: user_actor

        - `email_address: string`

          format: email

        - `ip_address: string`

        - `user_agent: string`

        - `user_id: string`

      - `UnauthenticatedUserActor object`

        - `type: optional "unauthenticated_user_actor"`

          default: unauthenticated_user_actor

        - `ip_address: string`

        - `user_agent: string`

        - `unauthenticated_email_address: optional string or null`

          format: email

      - `AnthropicActor object`

        - `type: optional "anthropic_actor"`

          default: anthropic_actor

        - `email_address: optional string or null`

          format: email

      - `SystemActor object`

        Automated background processing performed by Anthropic systems, acting
        without a user or customer credential.

        - `type: optional "system_actor"`

          default: system_actor

        - `service: optional string or null`

          Name of the automated process that performed the action, when known.

      - `AgentActor object`

        An agent acting under its own identity rather than a user's.

        - `type: optional "agent_actor"`

          default: agent_actor

        - `agent_id: string`

          The agent's ID, such as "cagt_01HX...".

      - `AdminAPIKeyActor object`

        - `type: optional "admin_api_key_actor"`

          default: admin_api_key_actor

        - `admin_api_key_id: string`

        - `ip_address: string`

        - `user_agent: string`

      - `ServiceAccountActor object`

        - `type: optional "service_account_actor"`

          default: service_account_actor

        - `ip_address: string`

        - `service_account_id: string`

        - `user_agent: string`

      - `ScimDirectorySyncActor object`

        - `type: optional "scim_directory_sync_actor"`

          default: scim_directory_sync_actor

        - `directory_id: string`

        - `workos_event_id: string`

        - `idp_connection_type: optional string or null`

      - `FederatedIdentityActor object`

        A federated external workload authenticated via a verified OIDC token.

        Carries the verified issuer, subject, and audience claims from the
        presented JWT.

        - `type: optional "federated_identity_actor"`

          default: federated_identity_actor

        - `issuer: string`

        - `subject: string`

        - `audience: optional array of string`

        - `ip_address: optional string or null`

        - `user_agent: optional string or null`

      - `FederatedActor object`

        An external identity asserted by a trusted provider — a cloud-provider
        gateway or a customer-registered federation issuer — acting without an
        Anthropic-provisioned account or service account.

        - `type: optional "federated_actor"`

          default: federated_actor

        - `provider: Aws or Azure or Gcp or Oidc`

          - `Aws object`

            Asserting party: the AWS account the organization is bound to.

            - `type: optional "aws"`

              default: aws

            - `account_id: string`

            - `signed_principal: string`

              The AWS-signed ARN of the IAM principal that requested the token.

          - `Azure object`

            Asserting party: the Azure subscription the organization is bound to.

            - `type: optional "azure"`

              default: azure

            - `subscription_id: string`

          - `Gcp object`

            Asserting party: the GCP project the organization is bound to.

            - `type: optional "gcp"`

              default: gcp

            - `project_number: string`

          - `Oidc object`

            Asserting party: a customer-registered OIDC federation issuer.

            - `type: optional "oidc"`

              default: oidc

            - `issuer: optional string or null`

              The federation issuer's URL. Null when the presented credential failed verification.

        - `ip_address: optional string or null`

        - `subject: optional string or null`

          The provider's verified identifier for the caller; its form depends on the provider.

        - `user_agent: optional string or null`

      - `AttestedDeviceActor object`

        An attested mobile device authenticated via Apple App Attest.

        - `type: optional "attested_device_actor"`

          default: attested_device_actor

        - `external_client_id: string`

        - `kid_hash: string`

        - `ip_address: optional string or null`

        - `user_agent: optional string or null`

    - `id: optional string`

      Unique identifier for the activity e.g. 'activity_abcd1234'

    - `alert_emails: optional array of string or null`

      Updated list of alert email addresses.

    - `alerted_roles: optional array of string or null`

      Updated list of alerted roles.

    - `created_at: optional string`

      When this activity occurred.

      format: date-time

    - `organization_id: optional string or null`

      Organization ID this activity is associated with

    - `organization_uuid: optional string or null`

      Organization UUID where the activity occurred. Null when the activity is not tied to an organization (for example, login and logout events or calls to the Compliance API).

  - `PlatformSpendLimitCreated object`

    An org-level fixed-dollar spend limit was created.

    - `type: optional "platform_spend_limit_created"`

      default: platform_spend_limit_created

    - `actor: APIActor or UserActor or UnauthenticatedUserActor or 9 more`

      - `APIActor object`

        - `type: optional "api_actor"`

          default: api_actor

        - `api_key_id: string`

        - `ip_address: string`

        - `user_agent: string`

      - `UserActor object`

        - `type: optional "user_actor"`

          default: user_actor

        - `email_address: string`

          format: email

        - `ip_address: string`

        - `user_agent: string`

        - `user_id: string`

      - `UnauthenticatedUserActor object`

        - `type: optional "unauthenticated_user_actor"`

          default: unauthenticated_user_actor

        - `ip_address: string`

        - `user_agent: string`

        - `unauthenticated_email_address: optional string or null`

          format: email

      - `AnthropicActor object`

        - `type: optional "anthropic_actor"`

          default: anthropic_actor

        - `email_address: optional string or null`

          format: email

      - `SystemActor object`

        Automated background processing performed by Anthropic systems, acting
        without a user or customer credential.

        - `type: optional "system_actor"`

          default: system_actor

        - `service: optional string or null`

          Name of the automated process that performed the action, when known.

      - `AgentActor object`

        An agent acting under its own identity rather than a user's.

        - `type: optional "agent_actor"`

          default: agent_actor

        - `agent_id: string`

          The agent's ID, such as "cagt_01HX...".

      - `AdminAPIKeyActor object`

        - `type: optional "admin_api_key_actor"`

          default: admin_api_key_actor

        - `admin_api_key_id: string`

        - `ip_address: string`

        - `user_agent: string`

      - `ServiceAccountActor object`

        - `type: optional "service_account_actor"`

          default: service_account_actor

        - `ip_address: string`

        - `service_account_id: string`

        - `user_agent: string`

      - `ScimDirectorySyncActor object`

        - `type: optional "scim_directory_sync_actor"`

          default: scim_directory_sync_actor

        - `directory_id: string`

        - `workos_event_id: string`

        - `idp_connection_type: optional string or null`

      - `FederatedIdentityActor object`

        A federated external workload authenticated via a verified OIDC token.

        Carries the verified issuer, subject, and audience claims from the
        presented JWT.

        - `type: optional "federated_identity_actor"`

          default: federated_identity_actor

        - `issuer: string`

        - `subject: string`

        - `audience: optional array of string`

        - `ip_address: optional string or null`

        - `user_agent: optional string or null`

      - `FederatedActor object`

        An external identity asserted by a trusted provider — a cloud-provider
        gateway or a customer-registered federation issuer — acting without an
        Anthropic-provisioned account or service account.

        - `type: optional "federated_actor"`

          default: federated_actor

        - `provider: Aws or Azure or Gcp or Oidc`

          - `Aws object`

            Asserting party: the AWS account the organization is bound to.

            - `type: optional "aws"`

              default: aws

            - `account_id: string`

            - `signed_principal: string`

              The AWS-signed ARN of the IAM principal that requested the token.

          - `Azure object`

            Asserting party: the Azure subscription the organization is bound to.

            - `type: optional "azure"`

              default: azure

            - `subscription_id: string`

          - `Gcp object`

            Asserting party: the GCP project the organization is bound to.

            - `type: optional "gcp"`

              default: gcp

            - `project_number: string`

          - `Oidc object`

            Asserting party: a customer-registered OIDC federation issuer.

            - `type: optional "oidc"`

              default: oidc

            - `issuer: optional string or null`

              The federation issuer's URL. Null when the presented credential failed verification.

        - `ip_address: optional string or null`

        - `subject: optional string or null`

          The provider's verified identifier for the caller; its form depends on the provider.

        - `user_agent: optional string or null`

      - `AttestedDeviceActor object`

        An attested mobile device authenticated via Apple App Attest.

        - `type: optional "attested_device_actor"`

          default: attested_device_actor

        - `external_client_id: string`

        - `kid_hash: string`

        - `ip_address: optional string or null`

        - `user_agent: optional string or null`

    - `id: optional string`

      Unique identifier for the activity e.g. 'activity_abcd1234'

    - `created_at: optional string`

      When this activity occurred.

      format: date-time

    - `limit_action: optional string or null`

      The action taken when the limit is reached (notify_only or notify_and_pause).

    - `limit_usd: optional number or null`

      The spend limit threshold in USD cents.

    - `organization_id: optional string or null`

      Organization ID this activity is associated with

    - `organization_uuid: optional string or null`

      Organization UUID where the activity occurred. Null when the activity is not tied to an organization (for example, login and logout events or calls to the Compliance API).

    - `request_source: optional "admin_api" or "console" or "unspecified" or null`

      Where the change was made: "console" (in the Claude Console) or "admin_api" (through the Admin API).

      - `"admin_api"`

      - `"console"`

      - `"unspecified"`

    - `tagged_spend_limit_id: optional string or null`

      Tagged ID of the spend limit (for example "spl_01..."), as the Admin API returns it.

  - `PlatformSpendLimitDeleted object`

    An org-level spend limit was removed.

    - `type: optional "platform_spend_limit_deleted"`

      default: platform_spend_limit_deleted

    - `actor: APIActor or UserActor or UnauthenticatedUserActor or 9 more`

      - `APIActor object`

        - `type: optional "api_actor"`

          default: api_actor

        - `api_key_id: string`

        - `ip_address: string`

        - `user_agent: string`

      - `UserActor object`

        - `type: optional "user_actor"`

          default: user_actor

        - `email_address: string`

          format: email

        - `ip_address: string`

        - `user_agent: string`

        - `user_id: string`

      - `UnauthenticatedUserActor object`

        - `type: optional "unauthenticated_user_actor"`

          default: unauthenticated_user_actor

        - `ip_address: string`

        - `user_agent: string`

        - `unauthenticated_email_address: optional string or null`

          format: email

      - `AnthropicActor object`

        - `type: optional "anthropic_actor"`

          default: anthropic_actor

        - `email_address: optional string or null`

          format: email

      - `SystemActor object`

        Automated background processing performed by Anthropic systems, acting
        without a user or customer credential.

        - `type: optional "system_actor"`

          default: system_actor

        - `service: optional string or null`

          Name of the automated process that performed the action, when known.

      - `AgentActor object`

        An agent acting under its own identity rather than a user's.

        - `type: optional "agent_actor"`

          default: agent_actor

        - `agent_id: string`

          The agent's ID, such as "cagt_01HX...".

      - `AdminAPIKeyActor object`

        - `type: optional "admin_api_key_actor"`

          default: admin_api_key_actor

        - `admin_api_key_id: string`

        - `ip_address: string`

        - `user_agent: string`

      - `ServiceAccountActor object`

        - `type: optional "service_account_actor"`

          default: service_account_actor

        - `ip_address: string`

        - `service_account_id: string`

        - `user_agent: string`

      - `ScimDirectorySyncActor object`

        - `type: optional "scim_directory_sync_actor"`

          default: scim_directory_sync_actor

        - `directory_id: string`

        - `workos_event_id: string`

        - `idp_connection_type: optional string or null`

      - `FederatedIdentityActor object`

        A federated external workload authenticated via a verified OIDC token.

        Carries the verified issuer, subject, and audience claims from the
        presented JWT.

        - `type: optional "federated_identity_actor"`

          default: federated_identity_actor

        - `issuer: string`

        - `subject: string`

        - `audience: optional array of string`

        - `ip_address: optional string or null`

        - `user_agent: optional string or null`

      - `FederatedActor object`

        An external identity asserted by a trusted provider — a cloud-provider
        gateway or a customer-registered federation issuer — acting without an
        Anthropic-provisioned account or service account.

        - `type: optional "federated_actor"`

          default: federated_actor

        - `provider: Aws or Azure or Gcp or Oidc`

          - `Aws object`

            Asserting party: the AWS account the organization is bound to.

            - `type: optional "aws"`

              default: aws

            - `account_id: string`

            - `signed_principal: string`

              The AWS-signed ARN of the IAM principal that requested the token.

          - `Azure object`

            Asserting party: the Azure subscription the organization is bound to.

            - `type: optional "azure"`

              default: azure

            - `subscription_id: string`

          - `Gcp object`

            Asserting party: the GCP project the organization is bound to.

            - `type: optional "gcp"`

              default: gcp

            - `project_number: string`

          - `Oidc object`

            Asserting party: a customer-registered OIDC federation issuer.

            - `type: optional "oidc"`

              default: oidc

            - `issuer: optional string or null`

              The federation issuer's URL. Null when the presented credential failed verification.

        - `ip_address: optional string or null`

        - `subject: optional string or null`

          The provider's verified identifier for the caller; its form depends on the provider.

        - `user_agent: optional string or null`

      - `AttestedDeviceActor object`

        An attested mobile device authenticated via Apple App Attest.

        - `type: optional "attested_device_actor"`

          default: attested_device_actor

        - `external_client_id: string`

        - `kid_hash: string`

        - `ip_address: optional string or null`

        - `user_agent: optional string or null`

    - `id: optional string`

      Unique identifier for the activity e.g. 'activity_abcd1234'

    - `created_at: optional string`

      When this activity occurred.

      format: date-time

    - `organization_id: optional string or null`

      Organization ID this activity is associated with

    - `organization_uuid: optional string or null`

      Organization UUID where the activity occurred. Null when the activity is not tied to an organization (for example, login and logout events or calls to the Compliance API).

    - `request_source: optional "admin_api" or "console" or "unspecified" or null`

      Where the change was made: "console" (in the Claude Console) or "admin_api" (through the Admin API).

      - `"admin_api"`

      - `"console"`

      - `"unspecified"`

    - `spend_limit_id: optional string or null`

      UUID of the deleted spend limit.

    - `tagged_spend_limit_id: optional string or null`

      Tagged ID of the spend limit (for example "spl_01..."), as the Admin API returns it.

  - `PlatformSpendLimitUpdated object`

    The amount of an org-level spend limit was changed, or the limit was snoozed or its snooze was removed.

    - `type: optional "platform_spend_limit_updated"`

      default: platform_spend_limit_updated

    - `actor: APIActor or UserActor or UnauthenticatedUserActor or 9 more`

      - `APIActor object`

        - `type: optional "api_actor"`

          default: api_actor

        - `api_key_id: string`

        - `ip_address: string`

        - `user_agent: string`

      - `UserActor object`

        - `type: optional "user_actor"`

          default: user_actor

        - `email_address: string`

          format: email

        - `ip_address: string`

        - `user_agent: string`

        - `user_id: string`

      - `UnauthenticatedUserActor object`

        - `type: optional "unauthenticated_user_actor"`

          default: unauthenticated_user_actor

        - `ip_address: string`

        - `user_agent: string`

        - `unauthenticated_email_address: optional string or null`

          format: email

      - `AnthropicActor object`

        - `type: optional "anthropic_actor"`

          default: anthropic_actor

        - `email_address: optional string or null`

          format: email

      - `SystemActor object`

        Automated background processing performed by Anthropic systems, acting
        without a user or customer credential.

        - `type: optional "system_actor"`

          default: system_actor

        - `service: optional string or null`

          Name of the automated process that performed the action, when known.

      - `AgentActor object`

        An agent acting under its own identity rather than a user's.

        - `type: optional "agent_actor"`

          default: agent_actor

        - `agent_id: string`

          The agent's ID, such as "cagt_01HX...".

      - `AdminAPIKeyActor object`

        - `type: optional "admin_api_key_actor"`

          default: admin_api_key_actor

        - `admin_api_key_id: string`

        - `ip_address: string`

        - `user_agent: string`

      - `ServiceAccountActor object`

        - `type: optional "service_account_actor"`

          default: service_account_actor

        - `ip_address: string`

        - `service_account_id: string`

        - `user_agent: string`

      - `ScimDirectorySyncActor object`

        - `type: optional "scim_directory_sync_actor"`

          default: scim_directory_sync_actor

        - `directory_id: string`

        - `workos_event_id: string`

        - `idp_connection_type: optional string or null`

      - `FederatedIdentityActor object`

        A federated external workload authenticated via a verified OIDC token.

        Carries the verified issuer, subject, and audience claims from the
        presented JWT.

        - `type: optional "federated_identity_actor"`

          default: federated_identity_actor

        - `issuer: string`

        - `subject: string`

        - `audience: optional array of string`

        - `ip_address: optional string or null`

        - `user_agent: optional string or null`

      - `FederatedActor object`

        An external identity asserted by a trusted provider — a cloud-provider
        gateway or a customer-registered federation issuer — acting without an
        Anthropic-provisioned account or service account.

        - `type: optional "federated_actor"`

          default: federated_actor

        - `provider: Aws or Azure or Gcp or Oidc`

          - `Aws object`

            Asserting party: the AWS account the organization is bound to.

            - `type: optional "aws"`

              default: aws

            - `account_id: string`

            - `signed_principal: string`

              The AWS-signed ARN of the IAM principal that requested the token.

          - `Azure object`

            Asserting party: the Azure subscription the organization is bound to.

            - `type: optional "azure"`

              default: azure

            - `subscription_id: string`

          - `Gcp object`

            Asserting party: the GCP project the organization is bound to.

            - `type: optional "gcp"`

              default: gcp

            - `project_number: string`

          - `Oidc object`

            Asserting party: a customer-registered OIDC federation issuer.

            - `type: optional "oidc"`

              default: oidc

            - `issuer: optional string or null`

              The federation issuer's URL. Null when the presented credential failed verification.

        - `ip_address: optional string or null`

        - `subject: optional string or null`

          The provider's verified identifier for the caller; its form depends on the provider.

        - `user_agent: optional string or null`

      - `AttestedDeviceActor object`

        An attested mobile device authenticated via Apple App Attest.

        - `type: optional "attested_device_actor"`

          default: attested_device_actor

        - `external_client_id: string`

        - `kid_hash: string`

        - `ip_address: optional string or null`

        - `user_agent: optional string or null`

    - `id: optional string`

      Unique identifier for the activity e.g. 'activity_abcd1234'

    - `created_at: optional string`

      When this activity occurred.

      format: date-time

    - `ignore: optional boolean or null`

      Whether the limit is being snoozed (ignored). Unset when the amount changed.

    - `limit_action: optional string or null`

      The action taken when the limit is reached (notify_only or notify_and_pause). Set only when the amount changed.

    - `limit_usd: optional number or null`

      The spend limit threshold in USD cents after the change. Set only when the amount changed.

    - `organization_id: optional string or null`

      Organization ID this activity is associated with

    - `organization_uuid: optional string or null`

      Organization UUID where the activity occurred. Null when the activity is not tied to an organization (for example, login and logout events or calls to the Compliance API).

    - `previous_limit_usd: optional number or null`

      The spend limit threshold in USD cents before the change. Set only when the amount changed.

    - `request_source: optional "admin_api" or "console" or "unspecified" or null`

      Where the change was made: "console" (in the Claude Console) or "admin_api" (through the Admin API).

      - `"admin_api"`

      - `"console"`

      - `"unspecified"`

    - `spend_limit_id: optional string or null`

      UUID of the spend limit.

    - `tagged_spend_limit_id: optional string or null`

      Tagged ID of the spend limit (for example "spl_01..."), as the Admin API returns it.

  - `PlatformTelemetryDestinationAutoDisabled object`

    A telemetry destination was disabled automatically after deliveries to it failed, so no telemetry is sent to it until an administrator enables it again.

    - `type: optional "platform_telemetry_destination_auto_disabled"`

      default: platform_telemetry_destination_auto_disabled

    - `actor: APIActor or UserActor or UnauthenticatedUserActor or 9 more`

      - `APIActor object`

        - `type: optional "api_actor"`

          default: api_actor

        - `api_key_id: string`

        - `ip_address: string`

        - `user_agent: string`

      - `UserActor object`

        - `type: optional "user_actor"`

          default: user_actor

        - `email_address: string`

          format: email

        - `ip_address: string`

        - `user_agent: string`

        - `user_id: string`

      - `UnauthenticatedUserActor object`

        - `type: optional "unauthenticated_user_actor"`

          default: unauthenticated_user_actor

        - `ip_address: string`

        - `user_agent: string`

        - `unauthenticated_email_address: optional string or null`

          format: email

      - `AnthropicActor object`

        - `type: optional "anthropic_actor"`

          default: anthropic_actor

        - `email_address: optional string or null`

          format: email

      - `SystemActor object`

        Automated background processing performed by Anthropic systems, acting
        without a user or customer credential.

        - `type: optional "system_actor"`

          default: system_actor

        - `service: optional string or null`

          Name of the automated process that performed the action, when known.

      - `AgentActor object`

        An agent acting under its own identity rather than a user's.

        - `type: optional "agent_actor"`

          default: agent_actor

        - `agent_id: string`

          The agent's ID, such as "cagt_01HX...".

      - `AdminAPIKeyActor object`

        - `type: optional "admin_api_key_actor"`

          default: admin_api_key_actor

        - `admin_api_key_id: string`

        - `ip_address: string`

        - `user_agent: string`

      - `ServiceAccountActor object`

        - `type: optional "service_account_actor"`

          default: service_account_actor

        - `ip_address: string`

        - `service_account_id: string`

        - `user_agent: string`

      - `ScimDirectorySyncActor object`

        - `type: optional "scim_directory_sync_actor"`

          default: scim_directory_sync_actor

        - `directory_id: string`

        - `workos_event_id: string`

        - `idp_connection_type: optional string or null`

      - `FederatedIdentityActor object`

        A federated external workload authenticated via a verified OIDC token.

        Carries the verified issuer, subject, and audience claims from the
        presented JWT.

        - `type: optional "federated_identity_actor"`

          default: federated_identity_actor

        - `issuer: string`

        - `subject: string`

        - `audience: optional array of string`

        - `ip_address: optional string or null`

        - `user_agent: optional string or null`

      - `FederatedActor object`

        An external identity asserted by a trusted provider — a cloud-provider
        gateway or a customer-registered federation issuer — acting without an
        Anthropic-provisioned account or service account.

        - `type: optional "federated_actor"`

          default: federated_actor

        - `provider: Aws or Azure or Gcp or Oidc`

          - `Aws object`

            Asserting party: the AWS account the organization is bound to.

            - `type: optional "aws"`

              default: aws

            - `account_id: string`

            - `signed_principal: string`

              The AWS-signed ARN of the IAM principal that requested the token.

          - `Azure object`

            Asserting party: the Azure subscription the organization is bound to.

            - `type: optional "azure"`

              default: azure

            - `subscription_id: string`

          - `Gcp object`

            Asserting party: the GCP project the organization is bound to.

            - `type: optional "gcp"`

              default: gcp

            - `project_number: string`

          - `Oidc object`

            Asserting party: a customer-registered OIDC federation issuer.

            - `type: optional "oidc"`

              default: oidc

            - `issuer: optional string or null`

              The federation issuer's URL. Null when the presented credential failed verification.

        - `ip_address: optional string or null`

        - `subject: optional string or null`

          The provider's verified identifier for the caller; its form depends on the provider.

        - `user_agent: optional string or null`

      - `AttestedDeviceActor object`

        An attested mobile device authenticated via Apple App Attest.

        - `type: optional "attested_device_actor"`

          default: attested_device_actor

        - `external_client_id: string`

        - `kid_hash: string`

        - `ip_address: optional string or null`

        - `user_agent: optional string or null`

    - `telemetry_destination_id: string`

      Tagged telemetry destination ID, e.g. "tdst_01HX...".

    - `trigger: "invalid_address" or "redirect" or "sustained_failure" or "unspecified"`

      Why the destination was disabled: deliveries failed for longer than Anthropic allows ("sustained_failure"), they failed that long and the hostname does not resolve to a public address ("invalid_address"), or the endpoint answered with an HTTP redirect ("redirect").

      - `"invalid_address"`

      - `"redirect"`

      - `"sustained_failure"`

      - `"unspecified"`

    - `id: optional string`

      Unique identifier for the activity e.g. 'activity_abcd1234'

    - `created_at: optional string`

      When this activity occurred.

      format: date-time

    - `organization_id: optional string or null`

      Organization ID this activity is associated with

    - `organization_uuid: optional string or null`

      Organization UUID where the activity occurred. Null when the activity is not tied to an organization (for example, login and logout events or calls to the Compliance API).

  - `PlatformTelemetryDestinationCreated object`

    A telemetry destination was registered for the organization.

    - `type: optional "platform_telemetry_destination_created"`

      default: platform_telemetry_destination_created

    - `actor: APIActor or UserActor or UnauthenticatedUserActor or 9 more`

      - `APIActor object`

        - `type: optional "api_actor"`

          default: api_actor

        - `api_key_id: string`

        - `ip_address: string`

        - `user_agent: string`

      - `UserActor object`

        - `type: optional "user_actor"`

          default: user_actor

        - `email_address: string`

          format: email

        - `ip_address: string`

        - `user_agent: string`

        - `user_id: string`

      - `UnauthenticatedUserActor object`

        - `type: optional "unauthenticated_user_actor"`

          default: unauthenticated_user_actor

        - `ip_address: string`

        - `user_agent: string`

        - `unauthenticated_email_address: optional string or null`

          format: email

      - `AnthropicActor object`

        - `type: optional "anthropic_actor"`

          default: anthropic_actor

        - `email_address: optional string or null`

          format: email

      - `SystemActor object`

        Automated background processing performed by Anthropic systems, acting
        without a user or customer credential.

        - `type: optional "system_actor"`

          default: system_actor

        - `service: optional string or null`

          Name of the automated process that performed the action, when known.

      - `AgentActor object`

        An agent acting under its own identity rather than a user's.

        - `type: optional "agent_actor"`

          default: agent_actor

        - `agent_id: string`

          The agent's ID, such as "cagt_01HX...".

      - `AdminAPIKeyActor object`

        - `type: optional "admin_api_key_actor"`

          default: admin_api_key_actor

        - `admin_api_key_id: string`

        - `ip_address: string`

        - `user_agent: string`

      - `ServiceAccountActor object`

        - `type: optional "service_account_actor"`

          default: service_account_actor

        - `ip_address: string`

        - `service_account_id: string`

        - `user_agent: string`

      - `ScimDirectorySyncActor object`

        - `type: optional "scim_directory_sync_actor"`

          default: scim_directory_sync_actor

        - `directory_id: string`

        - `workos_event_id: string`

        - `idp_connection_type: optional string or null`

      - `FederatedIdentityActor object`

        A federated external workload authenticated via a verified OIDC token.

        Carries the verified issuer, subject, and audience claims from the
        presented JWT.

        - `type: optional "federated_identity_actor"`

          default: federated_identity_actor

        - `issuer: string`

        - `subject: string`

        - `audience: optional array of string`

        - `ip_address: optional string or null`

        - `user_agent: optional string or null`

      - `FederatedActor object`

        An external identity asserted by a trusted provider — a cloud-provider
        gateway or a customer-registered federation issuer — acting without an
        Anthropic-provisioned account or service account.

        - `type: optional "federated_actor"`

          default: federated_actor

        - `provider: Aws or Azure or Gcp or Oidc`

          - `Aws object`

            Asserting party: the AWS account the organization is bound to.

            - `type: optional "aws"`

              default: aws

            - `account_id: string`

            - `signed_principal: string`

              The AWS-signed ARN of the IAM principal that requested the token.

          - `Azure object`

            Asserting party: the Azure subscription the organization is bound to.

            - `type: optional "azure"`

              default: azure

            - `subscription_id: string`

          - `Gcp object`

            Asserting party: the GCP project the organization is bound to.

            - `type: optional "gcp"`

              default: gcp

            - `project_number: string`

          - `Oidc object`

            Asserting party: a customer-registered OIDC federation issuer.

            - `type: optional "oidc"`

              default: oidc

            - `issuer: optional string or null`

              The federation issuer's URL. Null when the presented credential failed verification.

        - `ip_address: optional string or null`

        - `subject: optional string or null`

          The provider's verified identifier for the caller; its form depends on the provider.

        - `user_agent: optional string or null`

      - `AttestedDeviceActor object`

        An attested mobile device authenticated via Apple App Attest.

        - `type: optional "attested_device_actor"`

          default: attested_device_actor

        - `external_client_id: string`

        - `kid_hash: string`

        - `ip_address: optional string or null`

        - `user_agent: optional string or null`

    - `telemetry_destination_id: string`

      Tagged telemetry destination ID, e.g. "tdst_01HX...".

    - `id: optional string`

      Unique identifier for the activity e.g. 'activity_abcd1234'

    - `created_at: optional string`

      When this activity occurred.

      format: date-time

    - `endpoint_url: optional string or null`

      The scheme, host and port of the destination's endpoint URL, e.g. "https://collector.example.com", with no path. Older events can carry the whole URL as stored.

    - `organization_id: optional string or null`

      Organization ID this activity is associated with

    - `organization_uuid: optional string or null`

      Organization UUID where the activity occurred. Null when the activity is not tied to an organization (for example, login and logout events or calls to the Compliance API).

    - `traces: optional object or null`

      The destination's settings for traces.

      - `content_mode: string`

        What the exported spans contain: "metadata_only", or "content" when they also carry message and tool content.

      - `enabled: boolean`

        Whether the destination receives traces.

      - `endpoint_url: optional string or null`

        The scheme, host and port of the destination's separate traces URL, e.g. "https://collector.example.com", with no path. Older events can carry the whole URL as stored. Omitted when the destination has none; traces then go to the whole endpoint URL plus "/v1/traces".

      - `max_content_bytes: optional number or null`

        The most bytes of content that one exported span keeps; omitted when the destination sets no bound and only Anthropic's maximum applies.

    - `workspaces: optional object or null`

      Which workspaces the destination covers, as the API returns it: its type only, "all", "include" or "exclude". The workspaces put on its list by the same request are recorded as workspace_added activities.

      - `type: string`

        "all": every workspace of the organization; "include": the workspaces on the destination's list; "exclude": every workspace but those on its list.

  - `PlatformTelemetryDestinationDeleted object`

    A telemetry destination was deleted.

    - `type: optional "platform_telemetry_destination_deleted"`

      default: platform_telemetry_destination_deleted

    - `actor: APIActor or UserActor or UnauthenticatedUserActor or 9 more`

      - `APIActor object`

        - `type: optional "api_actor"`

          default: api_actor

        - `api_key_id: string`

        - `ip_address: string`

        - `user_agent: string`

      - `UserActor object`

        - `type: optional "user_actor"`

          default: user_actor

        - `email_address: string`

          format: email

        - `ip_address: string`

        - `user_agent: string`

        - `user_id: string`

      - `UnauthenticatedUserActor object`

        - `type: optional "unauthenticated_user_actor"`

          default: unauthenticated_user_actor

        - `ip_address: string`

        - `user_agent: string`

        - `unauthenticated_email_address: optional string or null`

          format: email

      - `AnthropicActor object`

        - `type: optional "anthropic_actor"`

          default: anthropic_actor

        - `email_address: optional string or null`

          format: email

      - `SystemActor object`

        Automated background processing performed by Anthropic systems, acting
        without a user or customer credential.

        - `type: optional "system_actor"`

          default: system_actor

        - `service: optional string or null`

          Name of the automated process that performed the action, when known.

      - `AgentActor object`

        An agent acting under its own identity rather than a user's.

        - `type: optional "agent_actor"`

          default: agent_actor

        - `agent_id: string`

          The agent's ID, such as "cagt_01HX...".

      - `AdminAPIKeyActor object`

        - `type: optional "admin_api_key_actor"`

          default: admin_api_key_actor

        - `admin_api_key_id: string`

        - `ip_address: string`

        - `user_agent: string`

      - `ServiceAccountActor object`

        - `type: optional "service_account_actor"`

          default: service_account_actor

        - `ip_address: string`

        - `service_account_id: string`

        - `user_agent: string`

      - `ScimDirectorySyncActor object`

        - `type: optional "scim_directory_sync_actor"`

          default: scim_directory_sync_actor

        - `directory_id: string`

        - `workos_event_id: string`

        - `idp_connection_type: optional string or null`

      - `FederatedIdentityActor object`

        A federated external workload authenticated via a verified OIDC token.

        Carries the verified issuer, subject, and audience claims from the
        presented JWT.

        - `type: optional "federated_identity_actor"`

          default: federated_identity_actor

        - `issuer: string`

        - `subject: string`

        - `audience: optional array of string`

        - `ip_address: optional string or null`

        - `user_agent: optional string or null`

      - `FederatedActor object`

        An external identity asserted by a trusted provider — a cloud-provider
        gateway or a customer-registered federation issuer — acting without an
        Anthropic-provisioned account or service account.

        - `type: optional "federated_actor"`

          default: federated_actor

        - `provider: Aws or Azure or Gcp or Oidc`

          - `Aws object`

            Asserting party: the AWS account the organization is bound to.

            - `type: optional "aws"`

              default: aws

            - `account_id: string`

            - `signed_principal: string`

              The AWS-signed ARN of the IAM principal that requested the token.

          - `Azure object`

            Asserting party: the Azure subscription the organization is bound to.

            - `type: optional "azure"`

              default: azure

            - `subscription_id: string`

          - `Gcp object`

            Asserting party: the GCP project the organization is bound to.

            - `type: optional "gcp"`

              default: gcp

            - `project_number: string`

          - `Oidc object`

            Asserting party: a customer-registered OIDC federation issuer.

            - `type: optional "oidc"`

              default: oidc

            - `issuer: optional string or null`

              The federation issuer's URL. Null when the presented credential failed verification.

        - `ip_address: optional string or null`

        - `subject: optional string or null`

          The provider's verified identifier for the caller; its form depends on the provider.

        - `user_agent: optional string or null`

      - `AttestedDeviceActor object`

        An attested mobile device authenticated via Apple App Attest.

        - `type: optional "attested_device_actor"`

          default: attested_device_actor

        - `external_client_id: string`

        - `kid_hash: string`

        - `ip_address: optional string or null`

        - `user_agent: optional string or null`

    - `telemetry_destination_id: string`

      Tagged telemetry destination ID, e.g. "tdst_01HX...".

    - `id: optional string`

      Unique identifier for the activity e.g. 'activity_abcd1234'

    - `created_at: optional string`

      When this activity occurred.

      format: date-time

    - `organization_id: optional string or null`

      Organization ID this activity is associated with

    - `organization_uuid: optional string or null`

      Organization UUID where the activity occurred. Null when the activity is not tied to an organization (for example, login and logout events or calls to the Compliance API).

  - `PlatformTelemetryDestinationUpdated object`

    A telemetry destination's configuration was updated. State changes and changes of its workspace scope (the type, or the list through an update's workspace_ids) are included; the workspaces an update took off or put on the list are also recorded as workspace_removed and workspace_added activities. Previous and current values are recorded only for the endpoint URL, the traces URL, the content mode and the workspaces type.

    - `type: optional "platform_telemetry_destination_updated"`

      default: platform_telemetry_destination_updated

    - `actor: APIActor or UserActor or UnauthenticatedUserActor or 9 more`

      - `APIActor object`

        - `type: optional "api_actor"`

          default: api_actor

        - `api_key_id: string`

        - `ip_address: string`

        - `user_agent: string`

      - `UserActor object`

        - `type: optional "user_actor"`

          default: user_actor

        - `email_address: string`

          format: email

        - `ip_address: string`

        - `user_agent: string`

        - `user_id: string`

      - `UnauthenticatedUserActor object`

        - `type: optional "unauthenticated_user_actor"`

          default: unauthenticated_user_actor

        - `ip_address: string`

        - `user_agent: string`

        - `unauthenticated_email_address: optional string or null`

          format: email

      - `AnthropicActor object`

        - `type: optional "anthropic_actor"`

          default: anthropic_actor

        - `email_address: optional string or null`

          format: email

      - `SystemActor object`

        Automated background processing performed by Anthropic systems, acting
        without a user or customer credential.

        - `type: optional "system_actor"`

          default: system_actor

        - `service: optional string or null`

          Name of the automated process that performed the action, when known.

      - `AgentActor object`

        An agent acting under its own identity rather than a user's.

        - `type: optional "agent_actor"`

          default: agent_actor

        - `agent_id: string`

          The agent's ID, such as "cagt_01HX...".

      - `AdminAPIKeyActor object`

        - `type: optional "admin_api_key_actor"`

          default: admin_api_key_actor

        - `admin_api_key_id: string`

        - `ip_address: string`

        - `user_agent: string`

      - `ServiceAccountActor object`

        - `type: optional "service_account_actor"`

          default: service_account_actor

        - `ip_address: string`

        - `service_account_id: string`

        - `user_agent: string`

      - `ScimDirectorySyncActor object`

        - `type: optional "scim_directory_sync_actor"`

          default: scim_directory_sync_actor

        - `directory_id: string`

        - `workos_event_id: string`

        - `idp_connection_type: optional string or null`

      - `FederatedIdentityActor object`

        A federated external workload authenticated via a verified OIDC token.

        Carries the verified issuer, subject, and audience claims from the
        presented JWT.

        - `type: optional "federated_identity_actor"`

          default: federated_identity_actor

        - `issuer: string`

        - `subject: string`

        - `audience: optional array of string`

        - `ip_address: optional string or null`

        - `user_agent: optional string or null`

      - `FederatedActor object`

        An external identity asserted by a trusted provider — a cloud-provider
        gateway or a customer-registered federation issuer — acting without an
        Anthropic-provisioned account or service account.

        - `type: optional "federated_actor"`

          default: federated_actor

        - `provider: Aws or Azure or Gcp or Oidc`

          - `Aws object`

            Asserting party: the AWS account the organization is bound to.

            - `type: optional "aws"`

              default: aws

            - `account_id: string`

            - `signed_principal: string`

              The AWS-signed ARN of the IAM principal that requested the token.

          - `Azure object`

            Asserting party: the Azure subscription the organization is bound to.

            - `type: optional "azure"`

              default: azure

            - `subscription_id: string`

          - `Gcp object`

            Asserting party: the GCP project the organization is bound to.

            - `type: optional "gcp"`

              default: gcp

            - `project_number: string`

          - `Oidc object`

            Asserting party: a customer-registered OIDC federation issuer.

            - `type: optional "oidc"`

              default: oidc

            - `issuer: optional string or null`

              The federation issuer's URL. Null when the presented credential failed verification.

        - `ip_address: optional string or null`

        - `subject: optional string or null`

          The provider's verified identifier for the caller; its form depends on the provider.

        - `user_agent: optional string or null`

      - `AttestedDeviceActor object`

        An attested mobile device authenticated via Apple App Attest.

        - `type: optional "attested_device_actor"`

          default: attested_device_actor

        - `external_client_id: string`

        - `kid_hash: string`

        - `ip_address: optional string or null`

        - `user_agent: optional string or null`

    - `telemetry_destination_id: string`

      Tagged telemetry destination ID, e.g. "tdst_01HX...".

    - `id: optional string`

      Unique identifier for the activity e.g. 'activity_abcd1234'

    - `created_at: optional string`

      When this activity occurred.

      format: date-time

    - `organization_id: optional string or null`

      Organization ID this activity is associated with

    - `organization_uuid: optional string or null`

      Organization UUID where the activity occurred. Null when the activity is not tied to an organization (for example, login and logout events or calls to the Compliance API).

    - `updated_fields: optional array of string`

      Names of the configuration fields whose value changed, e.g. "endpoint_url", "headers", "state"; "traces" when any setting for traces changed. Header names and values are never included.

    - `updates: optional array of object`

      The field-level value changes in this update, in this order: an "endpoint_url" entry when the endpoint URL changed, a "traces_endpoint_url" entry when the traces URL changed, a "traces_content_mode" entry when the content mode changed, and a "workspaces" entry ("all", "include" or "exclude") when the workspaces type changed; empty otherwise.

      - `type: "endpoint_url" or "traces_content_mode" or "traces_endpoint_url" or 2 more`

        The destination field that changed

        - `"endpoint_url"`

        - `"traces_content_mode"`

        - `"traces_endpoint_url"`

        - `"unspecified"`

        - `"workspaces"`

      - `current_value: string`

        Field value immediately after this change

      - `previous_value: string`

        Field value immediately before this change

  - `PlatformTelemetryDestinationWorkspaceAdded object`

    A workspace was added to the workspace list of a telemetry destination. When the list type is "include", the destination starts to receive the spans of that workspace; when it is "exclude", the destination stops receiving them.

    - `type: optional "platform_telemetry_destination_workspace_added"`

      default: platform_telemetry_destination_workspace_added

    - `actor: APIActor or UserActor or UnauthenticatedUserActor or 9 more`

      - `APIActor object`

        - `type: optional "api_actor"`

          default: api_actor

        - `api_key_id: string`

        - `ip_address: string`

        - `user_agent: string`

      - `UserActor object`

        - `type: optional "user_actor"`

          default: user_actor

        - `email_address: string`

          format: email

        - `ip_address: string`

        - `user_agent: string`

        - `user_id: string`

      - `UnauthenticatedUserActor object`

        - `type: optional "unauthenticated_user_actor"`

          default: unauthenticated_user_actor

        - `ip_address: string`

        - `user_agent: string`

        - `unauthenticated_email_address: optional string or null`

          format: email

      - `AnthropicActor object`

        - `type: optional "anthropic_actor"`

          default: anthropic_actor

        - `email_address: optional string or null`

          format: email

      - `SystemActor object`

        Automated background processing performed by Anthropic systems, acting
        without a user or customer credential.

        - `type: optional "system_actor"`

          default: system_actor

        - `service: optional string or null`

          Name of the automated process that performed the action, when known.

      - `AgentActor object`

        An agent acting under its own identity rather than a user's.

        - `type: optional "agent_actor"`

          default: agent_actor

        - `agent_id: string`

          The agent's ID, such as "cagt_01HX...".

      - `AdminAPIKeyActor object`

        - `type: optional "admin_api_key_actor"`

          default: admin_api_key_actor

        - `admin_api_key_id: string`

        - `ip_address: string`

        - `user_agent: string`

      - `ServiceAccountActor object`

        - `type: optional "service_account_actor"`

          default: service_account_actor

        - `ip_address: string`

        - `service_account_id: string`

        - `user_agent: string`

      - `ScimDirectorySyncActor object`

        - `type: optional "scim_directory_sync_actor"`

          default: scim_directory_sync_actor

        - `directory_id: string`

        - `workos_event_id: string`

        - `idp_connection_type: optional string or null`

      - `FederatedIdentityActor object`

        A federated external workload authenticated via a verified OIDC token.

        Carries the verified issuer, subject, and audience claims from the
        presented JWT.

        - `type: optional "federated_identity_actor"`

          default: federated_identity_actor

        - `issuer: string`

        - `subject: string`

        - `audience: optional array of string`

        - `ip_address: optional string or null`

        - `user_agent: optional string or null`

      - `FederatedActor object`

        An external identity asserted by a trusted provider — a cloud-provider
        gateway or a customer-registered federation issuer — acting without an
        Anthropic-provisioned account or service account.

        - `type: optional "federated_actor"`

          default: federated_actor

        - `provider: Aws or Azure or Gcp or Oidc`

          - `Aws object`

            Asserting party: the AWS account the organization is bound to.

            - `type: optional "aws"`

              default: aws

            - `account_id: string`

            - `signed_principal: string`

              The AWS-signed ARN of the IAM principal that requested the token.

          - `Azure object`

            Asserting party: the Azure subscription the organization is bound to.

            - `type: optional "azure"`

              default: azure

            - `subscription_id: string`

          - `Gcp object`

            Asserting party: the GCP project the organization is bound to.

            - `type: optional "gcp"`

              default: gcp

            - `project_number: string`

          - `Oidc object`

            Asserting party: a customer-registered OIDC federation issuer.

            - `type: optional "oidc"`

              default: oidc

            - `issuer: optional string or null`

              The federation issuer's URL. Null when the presented credential failed verification.

        - `ip_address: optional string or null`

        - `subject: optional string or null`

          The provider's verified identifier for the caller; its form depends on the provider.

        - `user_agent: optional string or null`

      - `AttestedDeviceActor object`

        An attested mobile device authenticated via Apple App Attest.

        - `type: optional "attested_device_actor"`

          default: attested_device_actor

        - `external_client_id: string`

        - `kid_hash: string`

        - `ip_address: optional string or null`

        - `user_agent: optional string or null`

    - `telemetry_destination_id: string`

      Tagged telemetry destination ID, e.g. "tdst_01HX...".

    - `workspace_id: string`

      Tagged ID of the workspace put on the list, e.g. "wrkspc_01HX...".

    - `id: optional string`

      Unique identifier for the activity e.g. 'activity_abcd1234'

    - `created_at: optional string`

      When this activity occurred.

      format: date-time

    - `organization_id: optional string or null`

      Organization ID this activity is associated with

    - `organization_uuid: optional string or null`

      Organization UUID where the activity occurred. Null when the activity is not tied to an organization (for example, login and logout events or calls to the Compliance API).

  - `PlatformTelemetryDestinationWorkspaceRemoved object`

    A workspace was removed from the workspace list of a telemetry destination, by a change to the list or because the destination was deleted. When the list type is "include", the destination stops receiving the spans of that workspace; when it is "exclude", the destination receives them again unless the destination was deleted.

    - `type: optional "platform_telemetry_destination_workspace_removed"`

      default: platform_telemetry_destination_workspace_removed

    - `actor: APIActor or UserActor or UnauthenticatedUserActor or 9 more`

      - `APIActor object`

        - `type: optional "api_actor"`

          default: api_actor

        - `api_key_id: string`

        - `ip_address: string`

        - `user_agent: string`

      - `UserActor object`

        - `type: optional "user_actor"`

          default: user_actor

        - `email_address: string`

          format: email

        - `ip_address: string`

        - `user_agent: string`

        - `user_id: string`

      - `UnauthenticatedUserActor object`

        - `type: optional "unauthenticated_user_actor"`

          default: unauthenticated_user_actor

        - `ip_address: string`

        - `user_agent: string`

        - `unauthenticated_email_address: optional string or null`

          format: email

      - `AnthropicActor object`

        - `type: optional "anthropic_actor"`

          default: anthropic_actor

        - `email_address: optional string or null`

          format: email

      - `SystemActor object`

        Automated background processing performed by Anthropic systems, acting
        without a user or customer credential.

        - `type: optional "system_actor"`

          default: system_actor

        - `service: optional string or null`

          Name of the automated process that performed the action, when known.

      - `AgentActor object`

        An agent acting under its own identity rather than a user's.

        - `type: optional "agent_actor"`

          default: agent_actor

        - `agent_id: string`

          The agent's ID, such as "cagt_01HX...".

      - `AdminAPIKeyActor object`

        - `type: optional "admin_api_key_actor"`

          default: admin_api_key_actor

        - `admin_api_key_id: string`

        - `ip_address: string`

        - `user_agent: string`

      - `ServiceAccountActor object`

        - `type: optional "service_account_actor"`

          default: service_account_actor

        - `ip_address: string`

        - `service_account_id: string`

        - `user_agent: string`

      - `ScimDirectorySyncActor object`

        - `type: optional "scim_directory_sync_actor"`

          default: scim_directory_sync_actor

        - `directory_id: string`

        - `workos_event_id: string`

        - `idp_connection_type: optional string or null`

      - `FederatedIdentityActor object`

        A federated external workload authenticated via a verified OIDC token.

        Carries the verified issuer, subject, and audience claims from the
        presented JWT.

        - `type: optional "federated_identity_actor"`

          default: federated_identity_actor

        - `issuer: string`

        - `subject: string`

        - `audience: optional array of string`

        - `ip_address: optional string or null`

        - `user_agent: optional string or null`

      - `FederatedActor object`

        An external identity asserted by a trusted provider — a cloud-provider
        gateway or a customer-registered federation issuer — acting without an
        Anthropic-provisioned account or service account.

        - `type: optional "federated_actor"`

          default: federated_actor

        - `provider: Aws or Azure or Gcp or Oidc`

          - `Aws object`

            Asserting party: the AWS account the organization is bound to.

            - `type: optional "aws"`

              default: aws

            - `account_id: string`

            - `signed_principal: string`

              The AWS-signed ARN of the IAM principal that requested the token.

          - `Azure object`

            Asserting party: the Azure subscription the organization is bound to.

            - `type: optional "azure"`

              default: azure

            - `subscription_id: string`

          - `Gcp object`

            Asserting party: the GCP project the organization is bound to.

            - `type: optional "gcp"`

              default: gcp

            - `project_number: string`

          - `Oidc object`

            Asserting party: a customer-registered OIDC federation issuer.

            - `type: optional "oidc"`

              default: oidc

            - `issuer: optional string or null`

              The federation issuer's URL. Null when the presented credential failed verification.

        - `ip_address: optional string or null`

        - `subject: optional string or null`

          The provider's verified identifier for the caller; its form depends on the provider.

        - `user_agent: optional string or null`

      - `AttestedDeviceActor object`

        An attested mobile device authenticated via Apple App Attest.

        - `type: optional "attested_device_actor"`

          default: attested_device_actor

        - `external_client_id: string`

        - `kid_hash: string`

        - `ip_address: optional string or null`

        - `user_agent: optional string or null`

    - `telemetry_destination_id: string`

      Tagged telemetry destination ID, e.g. "tdst_01HX...".

    - `workspace_id: string`

      Tagged ID of the workspace taken off the list, e.g. "wrkspc_01HX...".

    - `id: optional string`

      Unique identifier for the activity e.g. 'activity_abcd1234'

    - `created_at: optional string`

      When this activity occurred.

      format: date-time

    - `organization_id: optional string or null`

      Organization ID this activity is associated with

    - `organization_uuid: optional string or null`

      Organization UUID where the activity occurred. Null when the activity is not tied to an organization (for example, login and logout events or calls to the Compliance API).

  - `PlatformUsageReportClaudeCodeViewed object`

    The Claude Code usage report was viewed.

    - `type: optional "platform_usage_report_claude_code_viewed"`

      default: platform_usage_report_claude_code_viewed

    - `actor: APIActor or UserActor or UnauthenticatedUserActor or 9 more`

      - `APIActor object`

        - `type: optional "api_actor"`

          default: api_actor

        - `api_key_id: string`

        - `ip_address: string`

        - `user_agent: string`

      - `UserActor object`

        - `type: optional "user_actor"`

          default: user_actor

        - `email_address: string`

          format: email

        - `ip_address: string`

        - `user_agent: string`

        - `user_id: string`

      - `UnauthenticatedUserActor object`

        - `type: optional "unauthenticated_user_actor"`

          default: unauthenticated_user_actor

        - `ip_address: string`

        - `user_agent: string`

        - `unauthenticated_email_address: optional string or null`

          format: email

      - `AnthropicActor object`

        - `type: optional "anthropic_actor"`

          default: anthropic_actor

        - `email_address: optional string or null`

          format: email

      - `SystemActor object`

        Automated background processing performed by Anthropic systems, acting
        without a user or customer credential.

        - `type: optional "system_actor"`

          default: system_actor

        - `service: optional string or null`

          Name of the automated process that performed the action, when known.

      - `AgentActor object`

        An agent acting under its own identity rather than a user's.

        - `type: optional "agent_actor"`

          default: agent_actor

        - `agent_id: string`

          The agent's ID, such as "cagt_01HX...".

      - `AdminAPIKeyActor object`

        - `type: optional "admin_api_key_actor"`

          default: admin_api_key_actor

        - `admin_api_key_id: string`

        - `ip_address: string`

        - `user_agent: string`

      - `ServiceAccountActor object`

        - `type: optional "service_account_actor"`

          default: service_account_actor

        - `ip_address: string`

        - `service_account_id: string`

        - `user_agent: string`

      - `ScimDirectorySyncActor object`

        - `type: optional "scim_directory_sync_actor"`

          default: scim_directory_sync_actor

        - `directory_id: string`

        - `workos_event_id: string`

        - `idp_connection_type: optional string or null`

      - `FederatedIdentityActor object`

        A federated external workload authenticated via a verified OIDC token.

        Carries the verified issuer, subject, and audience claims from the
        presented JWT.

        - `type: optional "federated_identity_actor"`

          default: federated_identity_actor

        - `issuer: string`

        - `subject: string`

        - `audience: optional array of string`

        - `ip_address: optional string or null`

        - `user_agent: optional string or null`

      - `FederatedActor object`

        An external identity asserted by a trusted provider — a cloud-provider
        gateway or a customer-registered federation issuer — acting without an
        Anthropic-provisioned account or service account.

        - `type: optional "federated_actor"`

          default: federated_actor

        - `provider: Aws or Azure or Gcp or Oidc`

          - `Aws object`

            Asserting party: the AWS account the organization is bound to.

            - `type: optional "aws"`

              default: aws

            - `account_id: string`

            - `signed_principal: string`

              The AWS-signed ARN of the IAM principal that requested the token.

          - `Azure object`

            Asserting party: the Azure subscription the organization is bound to.

            - `type: optional "azure"`

              default: azure

            - `subscription_id: string`

          - `Gcp object`

            Asserting party: the GCP project the organization is bound to.

            - `type: optional "gcp"`

              default: gcp

            - `project_number: string`

          - `Oidc object`

            Asserting party: a customer-registered OIDC federation issuer.

            - `type: optional "oidc"`

              default: oidc

            - `issuer: optional string or null`

              The federation issuer's URL. Null when the presented credential failed verification.

        - `ip_address: optional string or null`

        - `subject: optional string or null`

          The provider's verified identifier for the caller; its form depends on the provider.

        - `user_agent: optional string or null`

      - `AttestedDeviceActor object`

        An attested mobile device authenticated via Apple App Attest.

        - `type: optional "attested_device_actor"`

          default: attested_device_actor

        - `external_client_id: string`

        - `kid_hash: string`

        - `ip_address: optional string or null`

        - `user_agent: optional string or null`

    - `id: optional string`

      Unique identifier for the activity e.g. 'activity_abcd1234'

    - `created_at: optional string`

      When this activity occurred.

      format: date-time

    - `organization_id: optional string or null`

      Organization ID this activity is associated with

    - `organization_uuid: optional string or null`

      Organization UUID where the activity occurred. Null when the activity is not tied to an organization (for example, login and logout events or calls to the Compliance API).

  - `PlatformUsageReportMessagesViewed object`

    The messages usage report was viewed.

    - `type: optional "platform_usage_report_messages_viewed"`

      default: platform_usage_report_messages_viewed

    - `actor: APIActor or UserActor or UnauthenticatedUserActor or 9 more`

      - `APIActor object`

        - `type: optional "api_actor"`

          default: api_actor

        - `api_key_id: string`

        - `ip_address: string`

        - `user_agent: string`

      - `UserActor object`

        - `type: optional "user_actor"`

          default: user_actor

        - `email_address: string`

          format: email

        - `ip_address: string`

        - `user_agent: string`

        - `user_id: string`

      - `UnauthenticatedUserActor object`

        - `type: optional "unauthenticated_user_actor"`

          default: unauthenticated_user_actor

        - `ip_address: string`

        - `user_agent: string`

        - `unauthenticated_email_address: optional string or null`

          format: email

      - `AnthropicActor object`

        - `type: optional "anthropic_actor"`

          default: anthropic_actor

        - `email_address: optional string or null`

          format: email

      - `SystemActor object`

        Automated background processing performed by Anthropic systems, acting
        without a user or customer credential.

        - `type: optional "system_actor"`

          default: system_actor

        - `service: optional string or null`

          Name of the automated process that performed the action, when known.

      - `AgentActor object`

        An agent acting under its own identity rather than a user's.

        - `type: optional "agent_actor"`

          default: agent_actor

        - `agent_id: string`

          The agent's ID, such as "cagt_01HX...".

      - `AdminAPIKeyActor object`

        - `type: optional "admin_api_key_actor"`

          default: admin_api_key_actor

        - `admin_api_key_id: string`

        - `ip_address: string`

        - `user_agent: string`

      - `ServiceAccountActor object`

        - `type: optional "service_account_actor"`

          default: service_account_actor

        - `ip_address: string`

        - `service_account_id: string`

        - `user_agent: string`

      - `ScimDirectorySyncActor object`

        - `type: optional "scim_directory_sync_actor"`

          default: scim_directory_sync_actor

        - `directory_id: string`

        - `workos_event_id: string`

        - `idp_connection_type: optional string or null`

      - `FederatedIdentityActor object`

        A federated external workload authenticated via a verified OIDC token.

        Carries the verified issuer, subject, and audience claims from the
        presented JWT.

        - `type: optional "federated_identity_actor"`

          default: federated_identity_actor

        - `issuer: string`

        - `subject: string`

        - `audience: optional array of string`

        - `ip_address: optional string or null`

        - `user_agent: optional string or null`

      - `FederatedActor object`

        An external identity asserted by a trusted provider — a cloud-provider
        gateway or a customer-registered federation issuer — acting without an
        Anthropic-provisioned account or service account.

        - `type: optional "federated_actor"`

          default: federated_actor

        - `provider: Aws or Azure or Gcp or Oidc`

          - `Aws object`

            Asserting party: the AWS account the organization is bound to.

            - `type: optional "aws"`

              default: aws

            - `account_id: string`

            - `signed_principal: string`

              The AWS-signed ARN of the IAM principal that requested the token.

          - `Azure object`

            Asserting party: the Azure subscription the organization is bound to.

            - `type: optional "azure"`

              default: azure

            - `subscription_id: string`

          - `Gcp object`

            Asserting party: the GCP project the organization is bound to.

            - `type: optional "gcp"`

              default: gcp

            - `project_number: string`

          - `Oidc object`

            Asserting party: a customer-registered OIDC federation issuer.

            - `type: optional "oidc"`

              default: oidc

            - `issuer: optional string or null`

              The federation issuer's URL. Null when the presented credential failed verification.

        - `ip_address: optional string or null`

        - `subject: optional string or null`

          The provider's verified identifier for the caller; its form depends on the provider.

        - `user_agent: optional string or null`

      - `AttestedDeviceActor object`

        An attested mobile device authenticated via Apple App Attest.

        - `type: optional "attested_device_actor"`

          default: attested_device_actor

        - `external_client_id: string`

        - `kid_hash: string`

        - `ip_address: optional string or null`

        - `user_agent: optional string or null`

    - `id: optional string`

      Unique identifier for the activity e.g. 'activity_abcd1234'

    - `created_at: optional string`

      When this activity occurred.

      format: date-time

    - `organization_id: optional string or null`

      Organization ID this activity is associated with

    - `organization_uuid: optional string or null`

      Organization UUID where the activity occurred. Null when the activity is not tied to an organization (for example, login and logout events or calls to the Compliance API).

  - `PlatformUserProfileDeleted object`

    A user profile was deleted.

    - `type: optional "platform_user_profile_deleted"`

      default: platform_user_profile_deleted

    - `actor: APIActor or UserActor or UnauthenticatedUserActor or 9 more`

      - `APIActor object`

        - `type: optional "api_actor"`

          default: api_actor

        - `api_key_id: string`

        - `ip_address: string`

        - `user_agent: string`

      - `UserActor object`

        - `type: optional "user_actor"`

          default: user_actor

        - `email_address: string`

          format: email

        - `ip_address: string`

        - `user_agent: string`

        - `user_id: string`

      - `UnauthenticatedUserActor object`

        - `type: optional "unauthenticated_user_actor"`

          default: unauthenticated_user_actor

        - `ip_address: string`

        - `user_agent: string`

        - `unauthenticated_email_address: optional string or null`

          format: email

      - `AnthropicActor object`

        - `type: optional "anthropic_actor"`

          default: anthropic_actor

        - `email_address: optional string or null`

          format: email

      - `SystemActor object`

        Automated background processing performed by Anthropic systems, acting
        without a user or customer credential.

        - `type: optional "system_actor"`

          default: system_actor

        - `service: optional string or null`

          Name of the automated process that performed the action, when known.

      - `AgentActor object`

        An agent acting under its own identity rather than a user's.

        - `type: optional "agent_actor"`

          default: agent_actor

        - `agent_id: string`

          The agent's ID, such as "cagt_01HX...".

      - `AdminAPIKeyActor object`

        - `type: optional "admin_api_key_actor"`

          default: admin_api_key_actor

        - `admin_api_key_id: string`

        - `ip_address: string`

        - `user_agent: string`

      - `ServiceAccountActor object`

        - `type: optional "service_account_actor"`

          default: service_account_actor

        - `ip_address: string`

        - `service_account_id: string`

        - `user_agent: string`

      - `ScimDirectorySyncActor object`

        - `type: optional "scim_directory_sync_actor"`

          default: scim_directory_sync_actor

        - `directory_id: string`

        - `workos_event_id: string`

        - `idp_connection_type: optional string or null`

      - `FederatedIdentityActor object`

        A federated external workload authenticated via a verified OIDC token.

        Carries the verified issuer, subject, and audience claims from the
        presented JWT.

        - `type: optional "federated_identity_actor"`

          default: federated_identity_actor

        - `issuer: string`

        - `subject: string`

        - `audience: optional array of string`

        - `ip_address: optional string or null`

        - `user_agent: optional string or null`

      - `FederatedActor object`

        An external identity asserted by a trusted provider — a cloud-provider
        gateway or a customer-registered federation issuer — acting without an
        Anthropic-provisioned account or service account.

        - `type: optional "federated_actor"`

          default: federated_actor

        - `provider: Aws or Azure or Gcp or Oidc`

          - `Aws object`

            Asserting party: the AWS account the organization is bound to.

            - `type: optional "aws"`

              default: aws

            - `account_id: string`

            - `signed_principal: string`

              The AWS-signed ARN of the IAM principal that requested the token.

          - `Azure object`

            Asserting party: the Azure subscription the organization is bound to.

            - `type: optional "azure"`

              default: azure

            - `subscription_id: string`

          - `Gcp object`

            Asserting party: the GCP project the organization is bound to.

            - `type: optional "gcp"`

              default: gcp

            - `project_number: string`

          - `Oidc object`

            Asserting party: a customer-registered OIDC federation issuer.

            - `type: optional "oidc"`

              default: oidc

            - `issuer: optional string or null`

              The federation issuer's URL. Null when the presented credential failed verification.

        - `ip_address: optional string or null`

        - `subject: optional string or null`

          The provider's verified identifier for the caller; its form depends on the provider.

        - `user_agent: optional string or null`

      - `AttestedDeviceActor object`

        An attested mobile device authenticated via Apple App Attest.

        - `type: optional "attested_device_actor"`

          default: attested_device_actor

        - `external_client_id: string`

        - `kid_hash: string`

        - `ip_address: optional string or null`

        - `user_agent: optional string or null`

    - `user_profile_id: string`

      Tagged ID of the deleted user profile

    - `id: optional string`

      Unique identifier for the activity e.g. 'activity_abcd1234'

    - `created_at: optional string`

      When this activity occurred.

      format: date-time

    - `organization_id: optional string or null`

      Organization ID this activity is associated with

    - `organization_uuid: optional string or null`

      Organization UUID where the activity occurred. Null when the activity is not tied to an organization (for example, login and logout events or calls to the Compliance API).

  - `PlatformUserProfileGoogleManagedDataControlsUpdated object`

    The Google-managed data controls of a user profile were updated.

    - `type: optional "platform_user_profile_google_managed_data_controls_updated"`

      default: platform_user_profile_google_managed_data_controls_updated

    - `actor: APIActor or UserActor or UnauthenticatedUserActor or 9 more`

      - `APIActor object`

        - `type: optional "api_actor"`

          default: api_actor

        - `api_key_id: string`

        - `ip_address: string`

        - `user_agent: string`

      - `UserActor object`

        - `type: optional "user_actor"`

          default: user_actor

        - `email_address: string`

          format: email

        - `ip_address: string`

        - `user_agent: string`

        - `user_id: string`

      - `UnauthenticatedUserActor object`

        - `type: optional "unauthenticated_user_actor"`

          default: unauthenticated_user_actor

        - `ip_address: string`

        - `user_agent: string`

        - `unauthenticated_email_address: optional string or null`

          format: email

      - `AnthropicActor object`

        - `type: optional "anthropic_actor"`

          default: anthropic_actor

        - `email_address: optional string or null`

          format: email

      - `SystemActor object`

        Automated background processing performed by Anthropic systems, acting
        without a user or customer credential.

        - `type: optional "system_actor"`

          default: system_actor

        - `service: optional string or null`

          Name of the automated process that performed the action, when known.

      - `AgentActor object`

        An agent acting under its own identity rather than a user's.

        - `type: optional "agent_actor"`

          default: agent_actor

        - `agent_id: string`

          The agent's ID, such as "cagt_01HX...".

      - `AdminAPIKeyActor object`

        - `type: optional "admin_api_key_actor"`

          default: admin_api_key_actor

        - `admin_api_key_id: string`

        - `ip_address: string`

        - `user_agent: string`

      - `ServiceAccountActor object`

        - `type: optional "service_account_actor"`

          default: service_account_actor

        - `ip_address: string`

        - `service_account_id: string`

        - `user_agent: string`

      - `ScimDirectorySyncActor object`

        - `type: optional "scim_directory_sync_actor"`

          default: scim_directory_sync_actor

        - `directory_id: string`

        - `workos_event_id: string`

        - `idp_connection_type: optional string or null`

      - `FederatedIdentityActor object`

        A federated external workload authenticated via a verified OIDC token.

        Carries the verified issuer, subject, and audience claims from the
        presented JWT.

        - `type: optional "federated_identity_actor"`

          default: federated_identity_actor

        - `issuer: string`

        - `subject: string`

        - `audience: optional array of string`

        - `ip_address: optional string or null`

        - `user_agent: optional string or null`

      - `FederatedActor object`

        An external identity asserted by a trusted provider — a cloud-provider
        gateway or a customer-registered federation issuer — acting without an
        Anthropic-provisioned account or service account.

        - `type: optional "federated_actor"`

          default: federated_actor

        - `provider: Aws or Azure or Gcp or Oidc`

          - `Aws object`

            Asserting party: the AWS account the organization is bound to.

            - `type: optional "aws"`

              default: aws

            - `account_id: string`

            - `signed_principal: string`

              The AWS-signed ARN of the IAM principal that requested the token.

          - `Azure object`

            Asserting party: the Azure subscription the organization is bound to.

            - `type: optional "azure"`

              default: azure

            - `subscription_id: string`

          - `Gcp object`

            Asserting party: the GCP project the organization is bound to.

            - `type: optional "gcp"`

              default: gcp

            - `project_number: string`

          - `Oidc object`

            Asserting party: a customer-registered OIDC federation issuer.

            - `type: optional "oidc"`

              default: oidc

            - `issuer: optional string or null`

              The federation issuer's URL. Null when the presented credential failed verification.

        - `ip_address: optional string or null`

        - `subject: optional string or null`

          The provider's verified identifier for the caller; its form depends on the provider.

        - `user_agent: optional string or null`

      - `AttestedDeviceActor object`

        An attested mobile device authenticated via Apple App Attest.

        - `type: optional "attested_device_actor"`

          default: attested_device_actor

        - `external_client_id: string`

        - `kid_hash: string`

        - `ip_address: optional string or null`

        - `user_agent: optional string or null`

    - `user_profile_id: string`

      Tagged ID of the user profile

    - `id: optional string`

      Unique identifier for the activity e.g. 'activity_abcd1234'

    - `created_at: optional string`

      When this activity occurred.

      format: date-time

    - `organization_id: optional string or null`

      Organization ID this activity is associated with

    - `organization_uuid: optional string or null`

      Organization UUID where the activity occurred. Null when the activity is not tied to an organization (for example, login and logout events or calls to the Compliance API).

    - `updates: optional array of object`

      The changes applied in this update

      - `type: "cmek_external_key_id" or "storage_bucket" or "unspecified"`

        The setting that changed

        - `"cmek_external_key_id"`

          The customer-managed encryption key configured for the region changed. `previous_value` and `current_value` are the IDs of the old and new External Keys.

        - `"storage_bucket"`

          The Cloud Storage bucket configured for the region changed. `previous_value` and `current_value` are the numbers of the Google Cloud projects that hold the old and new buckets, and are equal when both buckets are in one project.

        - `"unspecified"`

          Not used. No activity is recorded with this value.

      - `region: string`

        Region code the setting applies to, for example `us`

      - `current_value: optional string or null`

        Setting value immediately after this change; absent when the region has no value

      - `previous_value: optional string or null`

        Setting value immediately before this change; absent when the region had no value

  - `PlatformVaultArchived object`

    A vault was archived on the API platform. Credentials stored in the vault were archived with it.

    - `type: optional "platform_vault_archived"`

      default: platform_vault_archived

    - `actor: APIActor or UserActor or UnauthenticatedUserActor or 9 more`

      - `APIActor object`

        - `type: optional "api_actor"`

          default: api_actor

        - `api_key_id: string`

        - `ip_address: string`

        - `user_agent: string`

      - `UserActor object`

        - `type: optional "user_actor"`

          default: user_actor

        - `email_address: string`

          format: email

        - `ip_address: string`

        - `user_agent: string`

        - `user_id: string`

      - `UnauthenticatedUserActor object`

        - `type: optional "unauthenticated_user_actor"`

          default: unauthenticated_user_actor

        - `ip_address: string`

        - `user_agent: string`

        - `unauthenticated_email_address: optional string or null`

          format: email

      - `AnthropicActor object`

        - `type: optional "anthropic_actor"`

          default: anthropic_actor

        - `email_address: optional string or null`

          format: email

      - `SystemActor object`

        Automated background processing performed by Anthropic systems, acting
        without a user or customer credential.

        - `type: optional "system_actor"`

          default: system_actor

        - `service: optional string or null`

          Name of the automated process that performed the action, when known.

      - `AgentActor object`

        An agent acting under its own identity rather than a user's.

        - `type: optional "agent_actor"`

          default: agent_actor

        - `agent_id: string`

          The agent's ID, such as "cagt_01HX...".

      - `AdminAPIKeyActor object`

        - `type: optional "admin_api_key_actor"`

          default: admin_api_key_actor

        - `admin_api_key_id: string`

        - `ip_address: string`

        - `user_agent: string`

      - `ServiceAccountActor object`

        - `type: optional "service_account_actor"`

          default: service_account_actor

        - `ip_address: string`

        - `service_account_id: string`

        - `user_agent: string`

      - `ScimDirectorySyncActor object`

        - `type: optional "scim_directory_sync_actor"`

          default: scim_directory_sync_actor

        - `directory_id: string`

        - `workos_event_id: string`

        - `idp_connection_type: optional string or null`

      - `FederatedIdentityActor object`

        A federated external workload authenticated via a verified OIDC token.

        Carries the verified issuer, subject, and audience claims from the
        presented JWT.

        - `type: optional "federated_identity_actor"`

          default: federated_identity_actor

        - `issuer: string`

        - `subject: string`

        - `audience: optional array of string`

        - `ip_address: optional string or null`

        - `user_agent: optional string or null`

      - `FederatedActor object`

        An external identity asserted by a trusted provider — a cloud-provider
        gateway or a customer-registered federation issuer — acting without an
        Anthropic-provisioned account or service account.

        - `type: optional "federated_actor"`

          default: federated_actor

        - `provider: Aws or Azure or Gcp or Oidc`

          - `Aws object`

            Asserting party: the AWS account the organization is bound to.

            - `type: optional "aws"`

              default: aws

            - `account_id: string`

            - `signed_principal: string`

              The AWS-signed ARN of the IAM principal that requested the token.

          - `Azure object`

            Asserting party: the Azure subscription the organization is bound to.

            - `type: optional "azure"`

              default: azure

            - `subscription_id: string`

          - `Gcp object`

            Asserting party: the GCP project the organization is bound to.

            - `type: optional "gcp"`

              default: gcp

            - `project_number: string`

          - `Oidc object`

            Asserting party: a customer-registered OIDC federation issuer.

            - `type: optional "oidc"`

              default: oidc

            - `issuer: optional string or null`

              The federation issuer's URL. Null when the presented credential failed verification.

        - `ip_address: optional string or null`

        - `subject: optional string or null`

          The provider's verified identifier for the caller; its form depends on the provider.

        - `user_agent: optional string or null`

      - `AttestedDeviceActor object`

        An attested mobile device authenticated via Apple App Attest.

        - `type: optional "attested_device_actor"`

          default: attested_device_actor

        - `external_client_id: string`

        - `kid_hash: string`

        - `ip_address: optional string or null`

        - `user_agent: optional string or null`

    - `vault_id: string`

      The vault that was archived, e.g. "vlt_01HX...".

    - `id: optional string`

      Unique identifier for the activity e.g. 'activity_abcd1234'

    - `created_at: optional string`

      When this activity occurred.

      format: date-time

    - `organization_id: optional string or null`

      Organization ID this activity is associated with

    - `organization_uuid: optional string or null`

      Organization UUID where the activity occurred. Null when the activity is not tied to an organization (for example, login and logout events or calls to the Compliance API).

    - `workspace_id: optional string or null`

      Tagged ID of the workspace the vault belongs to, e.g. "wrkspc_01HX...".

  - `PlatformVaultCreated object`

    A vault was created on the API platform. Vaults are workspace-scoped containers that store credentials that agents use to access external tools.

    - `type: optional "platform_vault_created"`

      default: platform_vault_created

    - `actor: APIActor or UserActor or UnauthenticatedUserActor or 9 more`

      - `APIActor object`

        - `type: optional "api_actor"`

          default: api_actor

        - `api_key_id: string`

        - `ip_address: string`

        - `user_agent: string`

      - `UserActor object`

        - `type: optional "user_actor"`

          default: user_actor

        - `email_address: string`

          format: email

        - `ip_address: string`

        - `user_agent: string`

        - `user_id: string`

      - `UnauthenticatedUserActor object`

        - `type: optional "unauthenticated_user_actor"`

          default: unauthenticated_user_actor

        - `ip_address: string`

        - `user_agent: string`

        - `unauthenticated_email_address: optional string or null`

          format: email

      - `AnthropicActor object`

        - `type: optional "anthropic_actor"`

          default: anthropic_actor

        - `email_address: optional string or null`

          format: email

      - `SystemActor object`

        Automated background processing performed by Anthropic systems, acting
        without a user or customer credential.

        - `type: optional "system_actor"`

          default: system_actor

        - `service: optional string or null`

          Name of the automated process that performed the action, when known.

      - `AgentActor object`

        An agent acting under its own identity rather than a user's.

        - `type: optional "agent_actor"`

          default: agent_actor

        - `agent_id: string`

          The agent's ID, such as "cagt_01HX...".

      - `AdminAPIKeyActor object`

        - `type: optional "admin_api_key_actor"`

          default: admin_api_key_actor

        - `admin_api_key_id: string`

        - `ip_address: string`

        - `user_agent: string`

      - `ServiceAccountActor object`

        - `type: optional "service_account_actor"`

          default: service_account_actor

        - `ip_address: string`

        - `service_account_id: string`

        - `user_agent: string`

      - `ScimDirectorySyncActor object`

        - `type: optional "scim_directory_sync_actor"`

          default: scim_directory_sync_actor

        - `directory_id: string`

        - `workos_event_id: string`

        - `idp_connection_type: optional string or null`

      - `FederatedIdentityActor object`

        A federated external workload authenticated via a verified OIDC token.

        Carries the verified issuer, subject, and audience claims from the
        presented JWT.

        - `type: optional "federated_identity_actor"`

          default: federated_identity_actor

        - `issuer: string`

        - `subject: string`

        - `audience: optional array of string`

        - `ip_address: optional string or null`

        - `user_agent: optional string or null`

      - `FederatedActor object`

        An external identity asserted by a trusted provider — a cloud-provider
        gateway or a customer-registered federation issuer — acting without an
        Anthropic-provisioned account or service account.

        - `type: optional "federated_actor"`

          default: federated_actor

        - `provider: Aws or Azure or Gcp or Oidc`

          - `Aws object`

            Asserting party: the AWS account the organization is bound to.

            - `type: optional "aws"`

              default: aws

            - `account_id: string`

            - `signed_principal: string`

              The AWS-signed ARN of the IAM principal that requested the token.

          - `Azure object`

            Asserting party: the Azure subscription the organization is bound to.

            - `type: optional "azure"`

              default: azure

            - `subscription_id: string`

          - `Gcp object`

            Asserting party: the GCP project the organization is bound to.

            - `type: optional "gcp"`

              default: gcp

            - `project_number: string`

          - `Oidc object`

            Asserting party: a customer-registered OIDC federation issuer.

            - `type: optional "oidc"`

              default: oidc

            - `issuer: optional string or null`

              The federation issuer's URL. Null when the presented credential failed verification.

        - `ip_address: optional string or null`

        - `subject: optional string or null`

          The provider's verified identifier for the caller; its form depends on the provider.

        - `user_agent: optional string or null`

      - `AttestedDeviceActor object`

        An attested mobile device authenticated via Apple App Attest.

        - `type: optional "attested_device_actor"`

          default: attested_device_actor

        - `external_client_id: string`

        - `kid_hash: string`

        - `ip_address: optional string or null`

        - `user_agent: optional string or null`

    - `vault_id: string`

      The vault that was created, e.g. "vlt_01HX...".

    - `id: optional string`

      Unique identifier for the activity e.g. 'activity_abcd1234'

    - `created_at: optional string`

      When this activity occurred.

      format: date-time

    - `organization_id: optional string or null`

      Organization ID this activity is associated with

    - `organization_uuid: optional string or null`

      Organization UUID where the activity occurred. Null when the activity is not tied to an organization (for example, login and logout events or calls to the Compliance API).

    - `workspace_id: optional string or null`

      Tagged ID of the workspace the vault belongs to, e.g. "wrkspc_01HX...".

  - `PlatformVaultCredentialArchived object`

    A vault credential was archived on the API platform.

    - `type: optional "platform_vault_credential_archived"`

      default: platform_vault_credential_archived

    - `actor: APIActor or UserActor or UnauthenticatedUserActor or 9 more`

      - `APIActor object`

        - `type: optional "api_actor"`

          default: api_actor

        - `api_key_id: string`

        - `ip_address: string`

        - `user_agent: string`

      - `UserActor object`

        - `type: optional "user_actor"`

          default: user_actor

        - `email_address: string`

          format: email

        - `ip_address: string`

        - `user_agent: string`

        - `user_id: string`

      - `UnauthenticatedUserActor object`

        - `type: optional "unauthenticated_user_actor"`

          default: unauthenticated_user_actor

        - `ip_address: string`

        - `user_agent: string`

        - `unauthenticated_email_address: optional string or null`

          format: email

      - `AnthropicActor object`

        - `type: optional "anthropic_actor"`

          default: anthropic_actor

        - `email_address: optional string or null`

          format: email

      - `SystemActor object`

        Automated background processing performed by Anthropic systems, acting
        without a user or customer credential.

        - `type: optional "system_actor"`

          default: system_actor

        - `service: optional string or null`

          Name of the automated process that performed the action, when known.

      - `AgentActor object`

        An agent acting under its own identity rather than a user's.

        - `type: optional "agent_actor"`

          default: agent_actor

        - `agent_id: string`

          The agent's ID, such as "cagt_01HX...".

      - `AdminAPIKeyActor object`

        - `type: optional "admin_api_key_actor"`

          default: admin_api_key_actor

        - `admin_api_key_id: string`

        - `ip_address: string`

        - `user_agent: string`

      - `ServiceAccountActor object`

        - `type: optional "service_account_actor"`

          default: service_account_actor

        - `ip_address: string`

        - `service_account_id: string`

        - `user_agent: string`

      - `ScimDirectorySyncActor object`

        - `type: optional "scim_directory_sync_actor"`

          default: scim_directory_sync_actor

        - `directory_id: string`

        - `workos_event_id: string`

        - `idp_connection_type: optional string or null`

      - `FederatedIdentityActor object`

        A federated external workload authenticated via a verified OIDC token.

        Carries the verified issuer, subject, and audience claims from the
        presented JWT.

        - `type: optional "federated_identity_actor"`

          default: federated_identity_actor

        - `issuer: string`

        - `subject: string`

        - `audience: optional array of string`

        - `ip_address: optional string or null`

        - `user_agent: optional string or null`

      - `FederatedActor object`

        An external identity asserted by a trusted provider — a cloud-provider
        gateway or a customer-registered federation issuer — acting without an
        Anthropic-provisioned account or service account.

        - `type: optional "federated_actor"`

          default: federated_actor

        - `provider: Aws or Azure or Gcp or Oidc`

          - `Aws object`

            Asserting party: the AWS account the organization is bound to.

            - `type: optional "aws"`

              default: aws

            - `account_id: string`

            - `signed_principal: string`

              The AWS-signed ARN of the IAM principal that requested the token.

          - `Azure object`

            Asserting party: the Azure subscription the organization is bound to.

            - `type: optional "azure"`

              default: azure

            - `subscription_id: string`

          - `Gcp object`

            Asserting party: the GCP project the organization is bound to.

            - `type: optional "gcp"`

              default: gcp

            - `project_number: string`

          - `Oidc object`

            Asserting party: a customer-registered OIDC federation issuer.

            - `type: optional "oidc"`

              default: oidc

            - `issuer: optional string or null`

              The federation issuer's URL. Null when the presented credential failed verification.

        - `ip_address: optional string or null`

        - `subject: optional string or null`

          The provider's verified identifier for the caller; its form depends on the provider.

        - `user_agent: optional string or null`

      - `AttestedDeviceActor object`

        An attested mobile device authenticated via Apple App Attest.

        - `type: optional "attested_device_actor"`

          default: attested_device_actor

        - `external_client_id: string`

        - `kid_hash: string`

        - `ip_address: optional string or null`

        - `user_agent: optional string or null`

    - `credential_id: string`

      The credential that was archived, e.g. "vcrd_01HX...".

    - `vault_id: string`

      The vault the credential belongs to, e.g. "vlt_01HX...".

    - `id: optional string`

      Unique identifier for the activity e.g. 'activity_abcd1234'

    - `created_at: optional string`

      When this activity occurred.

      format: date-time

    - `organization_id: optional string or null`

      Organization ID this activity is associated with

    - `organization_uuid: optional string or null`

      Organization UUID where the activity occurred. Null when the activity is not tied to an organization (for example, login and logout events or calls to the Compliance API).

    - `workspace_id: optional string or null`

      Tagged ID of the workspace the vault belongs to, e.g. "wrkspc_01HX...".

  - `PlatformVaultCredentialCreated object`

    A credential was added to a vault on the API platform.

    - `type: optional "platform_vault_credential_created"`

      default: platform_vault_credential_created

    - `actor: APIActor or UserActor or UnauthenticatedUserActor or 9 more`

      - `APIActor object`

        - `type: optional "api_actor"`

          default: api_actor

        - `api_key_id: string`

        - `ip_address: string`

        - `user_agent: string`

      - `UserActor object`

        - `type: optional "user_actor"`

          default: user_actor

        - `email_address: string`

          format: email

        - `ip_address: string`

        - `user_agent: string`

        - `user_id: string`

      - `UnauthenticatedUserActor object`

        - `type: optional "unauthenticated_user_actor"`

          default: unauthenticated_user_actor

        - `ip_address: string`

        - `user_agent: string`

        - `unauthenticated_email_address: optional string or null`

          format: email

      - `AnthropicActor object`

        - `type: optional "anthropic_actor"`

          default: anthropic_actor

        - `email_address: optional string or null`

          format: email

      - `SystemActor object`

        Automated background processing performed by Anthropic systems, acting
        without a user or customer credential.

        - `type: optional "system_actor"`

          default: system_actor

        - `service: optional string or null`

          Name of the automated process that performed the action, when known.

      - `AgentActor object`

        An agent acting under its own identity rather than a user's.

        - `type: optional "agent_actor"`

          default: agent_actor

        - `agent_id: string`

          The agent's ID, such as "cagt_01HX...".

      - `AdminAPIKeyActor object`

        - `type: optional "admin_api_key_actor"`

          default: admin_api_key_actor

        - `admin_api_key_id: string`

        - `ip_address: string`

        - `user_agent: string`

      - `ServiceAccountActor object`

        - `type: optional "service_account_actor"`

          default: service_account_actor

        - `ip_address: string`

        - `service_account_id: string`

        - `user_agent: string`

      - `ScimDirectorySyncActor object`

        - `type: optional "scim_directory_sync_actor"`

          default: scim_directory_sync_actor

        - `directory_id: string`

        - `workos_event_id: string`

        - `idp_connection_type: optional string or null`

      - `FederatedIdentityActor object`

        A federated external workload authenticated via a verified OIDC token.

        Carries the verified issuer, subject, and audience claims from the
        presented JWT.

        - `type: optional "federated_identity_actor"`

          default: federated_identity_actor

        - `issuer: string`

        - `subject: string`

        - `audience: optional array of string`

        - `ip_address: optional string or null`

        - `user_agent: optional string or null`

      - `FederatedActor object`

        An external identity asserted by a trusted provider — a cloud-provider
        gateway or a customer-registered federation issuer — acting without an
        Anthropic-provisioned account or service account.

        - `type: optional "federated_actor"`

          default: federated_actor

        - `provider: Aws or Azure or Gcp or Oidc`

          - `Aws object`

            Asserting party: the AWS account the organization is bound to.

            - `type: optional "aws"`

              default: aws

            - `account_id: string`

            - `signed_principal: string`

              The AWS-signed ARN of the IAM principal that requested the token.

          - `Azure object`

            Asserting party: the Azure subscription the organization is bound to.

            - `type: optional "azure"`

              default: azure

            - `subscription_id: string`

          - `Gcp object`

            Asserting party: the GCP project the organization is bound to.

            - `type: optional "gcp"`

              default: gcp

            - `project_number: string`

          - `Oidc object`

            Asserting party: a customer-registered OIDC federation issuer.

            - `type: optional "oidc"`

              default: oidc

            - `issuer: optional string or null`

              The federation issuer's URL. Null when the presented credential failed verification.

        - `ip_address: optional string or null`

        - `subject: optional string or null`

          The provider's verified identifier for the caller; its form depends on the provider.

        - `user_agent: optional string or null`

      - `AttestedDeviceActor object`

        An attested mobile device authenticated via Apple App Attest.

        - `type: optional "attested_device_actor"`

          default: attested_device_actor

        - `external_client_id: string`

        - `kid_hash: string`

        - `ip_address: optional string or null`

        - `user_agent: optional string or null`

    - `credential_id: string`

      The credential that was created, e.g. "vcrd_01HX...".

    - `vault_id: string`

      The vault the credential belongs to, e.g. "vlt_01HX...".

    - `id: optional string`

      Unique identifier for the activity e.g. 'activity_abcd1234'

    - `created_at: optional string`

      When this activity occurred.

      format: date-time

    - `organization_id: optional string or null`

      Organization ID this activity is associated with

    - `organization_uuid: optional string or null`

      Organization UUID where the activity occurred. Null when the activity is not tied to an organization (for example, login and logout events or calls to the Compliance API).

    - `workspace_id: optional string or null`

      Tagged ID of the workspace the vault belongs to, e.g. "wrkspc_01HX...".

  - `PlatformVaultCredentialDeleted object`

    A vault credential was permanently deleted on the API platform.

    - `type: optional "platform_vault_credential_deleted"`

      default: platform_vault_credential_deleted

    - `actor: APIActor or UserActor or UnauthenticatedUserActor or 9 more`

      - `APIActor object`

        - `type: optional "api_actor"`

          default: api_actor

        - `api_key_id: string`

        - `ip_address: string`

        - `user_agent: string`

      - `UserActor object`

        - `type: optional "user_actor"`

          default: user_actor

        - `email_address: string`

          format: email

        - `ip_address: string`

        - `user_agent: string`

        - `user_id: string`

      - `UnauthenticatedUserActor object`

        - `type: optional "unauthenticated_user_actor"`

          default: unauthenticated_user_actor

        - `ip_address: string`

        - `user_agent: string`

        - `unauthenticated_email_address: optional string or null`

          format: email

      - `AnthropicActor object`

        - `type: optional "anthropic_actor"`

          default: anthropic_actor

        - `email_address: optional string or null`

          format: email

      - `SystemActor object`

        Automated background processing performed by Anthropic systems, acting
        without a user or customer credential.

        - `type: optional "system_actor"`

          default: system_actor

        - `service: optional string or null`

          Name of the automated process that performed the action, when known.

      - `AgentActor object`

        An agent acting under its own identity rather than a user's.

        - `type: optional "agent_actor"`

          default: agent_actor

        - `agent_id: string`

          The agent's ID, such as "cagt_01HX...".

      - `AdminAPIKeyActor object`

        - `type: optional "admin_api_key_actor"`

          default: admin_api_key_actor

        - `admin_api_key_id: string`

        - `ip_address: string`

        - `user_agent: string`

      - `ServiceAccountActor object`

        - `type: optional "service_account_actor"`

          default: service_account_actor

        - `ip_address: string`

        - `service_account_id: string`

        - `user_agent: string`

      - `ScimDirectorySyncActor object`

        - `type: optional "scim_directory_sync_actor"`

          default: scim_directory_sync_actor

        - `directory_id: string`

        - `workos_event_id: string`

        - `idp_connection_type: optional string or null`

      - `FederatedIdentityActor object`

        A federated external workload authenticated via a verified OIDC token.

        Carries the verified issuer, subject, and audience claims from the
        presented JWT.

        - `type: optional "federated_identity_actor"`

          default: federated_identity_actor

        - `issuer: string`

        - `subject: string`

        - `audience: optional array of string`

        - `ip_address: optional string or null`

        - `user_agent: optional string or null`

      - `FederatedActor object`

        An external identity asserted by a trusted provider — a cloud-provider
        gateway or a customer-registered federation issuer — acting without an
        Anthropic-provisioned account or service account.

        - `type: optional "federated_actor"`

          default: federated_actor

        - `provider: Aws or Azure or Gcp or Oidc`

          - `Aws object`

            Asserting party: the AWS account the organization is bound to.

            - `type: optional "aws"`

              default: aws

            - `account_id: string`

            - `signed_principal: string`

              The AWS-signed ARN of the IAM principal that requested the token.

          - `Azure object`

            Asserting party: the Azure subscription the organization is bound to.

            - `type: optional "azure"`

              default: azure

            - `subscription_id: string`

          - `Gcp object`

            Asserting party: the GCP project the organization is bound to.

            - `type: optional "gcp"`

              default: gcp

            - `project_number: string`

          - `Oidc object`

            Asserting party: a customer-registered OIDC federation issuer.

            - `type: optional "oidc"`

              default: oidc

            - `issuer: optional string or null`

              The federation issuer's URL. Null when the presented credential failed verification.

        - `ip_address: optional string or null`

        - `subject: optional string or null`

          The provider's verified identifier for the caller; its form depends on the provider.

        - `user_agent: optional string or null`

      - `AttestedDeviceActor object`

        An attested mobile device authenticated via Apple App Attest.

        - `type: optional "attested_device_actor"`

          default: attested_device_actor

        - `external_client_id: string`

        - `kid_hash: string`

        - `ip_address: optional string or null`

        - `user_agent: optional string or null`

    - `credential_id: string`

      The credential that was deleted, e.g. "vcrd_01HX...".

    - `vault_id: string`

      The vault the credential belonged to, e.g. "vlt_01HX...".

    - `id: optional string`

      Unique identifier for the activity e.g. 'activity_abcd1234'

    - `created_at: optional string`

      When this activity occurred.

      format: date-time

    - `organization_id: optional string or null`

      Organization ID this activity is associated with

    - `organization_uuid: optional string or null`

      Organization UUID where the activity occurred. Null when the activity is not tied to an organization (for example, login and logout events or calls to the Compliance API).

    - `workspace_id: optional string or null`

      Tagged ID of the workspace the vault belongs to, e.g. "wrkspc_01HX...".

  - `PlatformVaultCredentialUpdated object`

    A vault credential's settings were updated on the API platform.

    - `type: optional "platform_vault_credential_updated"`

      default: platform_vault_credential_updated

    - `actor: APIActor or UserActor or UnauthenticatedUserActor or 9 more`

      - `APIActor object`

        - `type: optional "api_actor"`

          default: api_actor

        - `api_key_id: string`

        - `ip_address: string`

        - `user_agent: string`

      - `UserActor object`

        - `type: optional "user_actor"`

          default: user_actor

        - `email_address: string`

          format: email

        - `ip_address: string`

        - `user_agent: string`

        - `user_id: string`

      - `UnauthenticatedUserActor object`

        - `type: optional "unauthenticated_user_actor"`

          default: unauthenticated_user_actor

        - `ip_address: string`

        - `user_agent: string`

        - `unauthenticated_email_address: optional string or null`

          format: email

      - `AnthropicActor object`

        - `type: optional "anthropic_actor"`

          default: anthropic_actor

        - `email_address: optional string or null`

          format: email

      - `SystemActor object`

        Automated background processing performed by Anthropic systems, acting
        without a user or customer credential.

        - `type: optional "system_actor"`

          default: system_actor

        - `service: optional string or null`

          Name of the automated process that performed the action, when known.

      - `AgentActor object`

        An agent acting under its own identity rather than a user's.

        - `type: optional "agent_actor"`

          default: agent_actor

        - `agent_id: string`

          The agent's ID, such as "cagt_01HX...".

      - `AdminAPIKeyActor object`

        - `type: optional "admin_api_key_actor"`

          default: admin_api_key_actor

        - `admin_api_key_id: string`

        - `ip_address: string`

        - `user_agent: string`

      - `ServiceAccountActor object`

        - `type: optional "service_account_actor"`

          default: service_account_actor

        - `ip_address: string`

        - `service_account_id: string`

        - `user_agent: string`

      - `ScimDirectorySyncActor object`

        - `type: optional "scim_directory_sync_actor"`

          default: scim_directory_sync_actor

        - `directory_id: string`

        - `workos_event_id: string`

        - `idp_connection_type: optional string or null`

      - `FederatedIdentityActor object`

        A federated external workload authenticated via a verified OIDC token.

        Carries the verified issuer, subject, and audience claims from the
        presented JWT.

        - `type: optional "federated_identity_actor"`

          default: federated_identity_actor

        - `issuer: string`

        - `subject: string`

        - `audience: optional array of string`

        - `ip_address: optional string or null`

        - `user_agent: optional string or null`

      - `FederatedActor object`

        An external identity asserted by a trusted provider — a cloud-provider
        gateway or a customer-registered federation issuer — acting without an
        Anthropic-provisioned account or service account.

        - `type: optional "federated_actor"`

          default: federated_actor

        - `provider: Aws or Azure or Gcp or Oidc`

          - `Aws object`

            Asserting party: the AWS account the organization is bound to.

            - `type: optional "aws"`

              default: aws

            - `account_id: string`

            - `signed_principal: string`

              The AWS-signed ARN of the IAM principal that requested the token.

          - `Azure object`

            Asserting party: the Azure subscription the organization is bound to.

            - `type: optional "azure"`

              default: azure

            - `subscription_id: string`

          - `Gcp object`

            Asserting party: the GCP project the organization is bound to.

            - `type: optional "gcp"`

              default: gcp

            - `project_number: string`

          - `Oidc object`

            Asserting party: a customer-registered OIDC federation issuer.

            - `type: optional "oidc"`

              default: oidc

            - `issuer: optional string or null`

              The federation issuer's URL. Null when the presented credential failed verification.

        - `ip_address: optional string or null`

        - `subject: optional string or null`

          The provider's verified identifier for the caller; its form depends on the provider.

        - `user_agent: optional string or null`

      - `AttestedDeviceActor object`

        An attested mobile device authenticated via Apple App Attest.

        - `type: optional "attested_device_actor"`

          default: attested_device_actor

        - `external_client_id: string`

        - `kid_hash: string`

        - `ip_address: optional string or null`

        - `user_agent: optional string or null`

    - `credential_id: string`

      The credential that was updated, e.g. "vcrd_01HX...".

    - `vault_id: string`

      The vault the credential belongs to, e.g. "vlt_01HX...".

    - `id: optional string`

      Unique identifier for the activity e.g. 'activity_abcd1234'

    - `created_at: optional string`

      When this activity occurred.

      format: date-time

    - `organization_id: optional string or null`

      Organization ID this activity is associated with

    - `organization_uuid: optional string or null`

      Organization UUID where the activity occurred. Null when the activity is not tied to an organization (for example, login and logout events or calls to the Compliance API).

    - `updated_fields: optional array of string`

      Names of the settings included in the update, e.g. "display_name", "metadata", "auth". Values are not recorded.

    - `workspace_id: optional string or null`

      Tagged ID of the workspace the vault belongs to, e.g. "wrkspc_01HX...".

  - `PlatformVaultDeleted object`

    A vault was permanently deleted on the API platform. Credentials stored in the vault were deleted with it.

    - `type: optional "platform_vault_deleted"`

      default: platform_vault_deleted

    - `actor: APIActor or UserActor or UnauthenticatedUserActor or 9 more`

      - `APIActor object`

        - `type: optional "api_actor"`

          default: api_actor

        - `api_key_id: string`

        - `ip_address: string`

        - `user_agent: string`

      - `UserActor object`

        - `type: optional "user_actor"`

          default: user_actor

        - `email_address: string`

          format: email

        - `ip_address: string`

        - `user_agent: string`

        - `user_id: string`

      - `UnauthenticatedUserActor object`

        - `type: optional "unauthenticated_user_actor"`

          default: unauthenticated_user_actor

        - `ip_address: string`

        - `user_agent: string`

        - `unauthenticated_email_address: optional string or null`

          format: email

      - `AnthropicActor object`

        - `type: optional "anthropic_actor"`

          default: anthropic_actor

        - `email_address: optional string or null`

          format: email

      - `SystemActor object`

        Automated background processing performed by Anthropic systems, acting
        without a user or customer credential.

        - `type: optional "system_actor"`

          default: system_actor

        - `service: optional string or null`

          Name of the automated process that performed the action, when known.

      - `AgentActor object`

        An agent acting under its own identity rather than a user's.

        - `type: optional "agent_actor"`

          default: agent_actor

        - `agent_id: string`

          The agent's ID, such as "cagt_01HX...".

      - `AdminAPIKeyActor object`

        - `type: optional "admin_api_key_actor"`

          default: admin_api_key_actor

        - `admin_api_key_id: string`

        - `ip_address: string`

        - `user_agent: string`

      - `ServiceAccountActor object`

        - `type: optional "service_account_actor"`

          default: service_account_actor

        - `ip_address: string`

        - `service_account_id: string`

        - `user_agent: string`

      - `ScimDirectorySyncActor object`

        - `type: optional "scim_directory_sync_actor"`

          default: scim_directory_sync_actor

        - `directory_id: string`

        - `workos_event_id: string`

        - `idp_connection_type: optional string or null`

      - `FederatedIdentityActor object`

        A federated external workload authenticated via a verified OIDC token.

        Carries the verified issuer, subject, and audience claims from the
        presented JWT.

        - `type: optional "federated_identity_actor"`

          default: federated_identity_actor

        - `issuer: string`

        - `subject: string`

        - `audience: optional array of string`

        - `ip_address: optional string or null`

        - `user_agent: optional string or null`

      - `FederatedActor object`

        An external identity asserted by a trusted provider — a cloud-provider
        gateway or a customer-registered federation issuer — acting without an
        Anthropic-provisioned account or service account.

        - `type: optional "federated_actor"`

          default: federated_actor

        - `provider: Aws or Azure or Gcp or Oidc`

          - `Aws object`

            Asserting party: the AWS account the organization is bound to.

            - `type: optional "aws"`

              default: aws

            - `account_id: string`

            - `signed_principal: string`

              The AWS-signed ARN of the IAM principal that requested the token.

          - `Azure object`

            Asserting party: the Azure subscription the organization is bound to.

            - `type: optional "azure"`

              default: azure

            - `subscription_id: string`

          - `Gcp object`

            Asserting party: the GCP project the organization is bound to.

            - `type: optional "gcp"`

              default: gcp

            - `project_number: string`

          - `Oidc object`

            Asserting party: a customer-registered OIDC federation issuer.

            - `type: optional "oidc"`

              default: oidc

            - `issuer: optional string or null`

              The federation issuer's URL. Null when the presented credential failed verification.

        - `ip_address: optional string or null`

        - `subject: optional string or null`

          The provider's verified identifier for the caller; its form depends on the provider.

        - `user_agent: optional string or null`

      - `AttestedDeviceActor object`

        An attested mobile device authenticated via Apple App Attest.

        - `type: optional "attested_device_actor"`

          default: attested_device_actor

        - `external_client_id: string`

        - `kid_hash: string`

        - `ip_address: optional string or null`

        - `user_agent: optional string or null`

    - `vault_id: string`

      The vault that was deleted, e.g. "vlt_01HX...".

    - `id: optional string`

      Unique identifier for the activity e.g. 'activity_abcd1234'

    - `created_at: optional string`

      When this activity occurred.

      format: date-time

    - `organization_id: optional string or null`

      Organization ID this activity is associated with

    - `organization_uuid: optional string or null`

      Organization UUID where the activity occurred. Null when the activity is not tied to an organization (for example, login and logout events or calls to the Compliance API).

    - `workspace_id: optional string or null`

      Tagged ID of the workspace the vault belongs to, e.g. "wrkspc_01HX...".

  - `PlatformVaultUpdated object`

    A vault's settings were updated on the API platform.

    - `type: optional "platform_vault_updated"`

      default: platform_vault_updated

    - `actor: APIActor or UserActor or UnauthenticatedUserActor or 9 more`

      - `APIActor object`

        - `type: optional "api_actor"`

          default: api_actor

        - `api_key_id: string`

        - `ip_address: string`

        - `user_agent: string`

      - `UserActor object`

        - `type: optional "user_actor"`

          default: user_actor

        - `email_address: string`

          format: email

        - `ip_address: string`

        - `user_agent: string`

        - `user_id: string`

      - `UnauthenticatedUserActor object`

        - `type: optional "unauthenticated_user_actor"`

          default: unauthenticated_user_actor

        - `ip_address: string`

        - `user_agent: string`

        - `unauthenticated_email_address: optional string or null`

          format: email

      - `AnthropicActor object`

        - `type: optional "anthropic_actor"`

          default: anthropic_actor

        - `email_address: optional string or null`

          format: email

      - `SystemActor object`

        Automated background processing performed by Anthropic systems, acting
        without a user or customer credential.

        - `type: optional "system_actor"`

          default: system_actor

        - `service: optional string or null`

          Name of the automated process that performed the action, when known.

      - `AgentActor object`

        An agent acting under its own identity rather than a user's.

        - `type: optional "agent_actor"`

          default: agent_actor

        - `agent_id: string`

          The agent's ID, such as "cagt_01HX...".

      - `AdminAPIKeyActor object`

        - `type: optional "admin_api_key_actor"`

          default: admin_api_key_actor

        - `admin_api_key_id: string`

        - `ip_address: string`

        - `user_agent: string`

      - `ServiceAccountActor object`

        - `type: optional "service_account_actor"`

          default: service_account_actor

        - `ip_address: string`

        - `service_account_id: string`

        - `user_agent: string`

      - `ScimDirectorySyncActor object`

        - `type: optional "scim_directory_sync_actor"`

          default: scim_directory_sync_actor

        - `directory_id: string`

        - `workos_event_id: string`

        - `idp_connection_type: optional string or null`

      - `FederatedIdentityActor object`

        A federated external workload authenticated via a verified OIDC token.

        Carries the verified issuer, subject, and audience claims from the
        presented JWT.

        - `type: optional "federated_identity_actor"`

          default: federated_identity_actor

        - `issuer: string`

        - `subject: string`

        - `audience: optional array of string`

        - `ip_address: optional string or null`

        - `user_agent: optional string or null`

      - `FederatedActor object`

        An external identity asserted by a trusted provider — a cloud-provider
        gateway or a customer-registered federation issuer — acting without an
        Anthropic-provisioned account or service account.

        - `type: optional "federated_actor"`

          default: federated_actor

        - `provider: Aws or Azure or Gcp or Oidc`

          - `Aws object`

            Asserting party: the AWS account the organization is bound to.

            - `type: optional "aws"`

              default: aws

            - `account_id: string`

            - `signed_principal: string`

              The AWS-signed ARN of the IAM principal that requested the token.

          - `Azure object`

            Asserting party: the Azure subscription the organization is bound to.

            - `type: optional "azure"`

              default: azure

            - `subscription_id: string`

          - `Gcp object`

            Asserting party: the GCP project the organization is bound to.

            - `type: optional "gcp"`

              default: gcp

            - `project_number: string`

          - `Oidc object`

            Asserting party: a customer-registered OIDC federation issuer.

            - `type: optional "oidc"`

              default: oidc

            - `issuer: optional string or null`

              The federation issuer's URL. Null when the presented credential failed verification.

        - `ip_address: optional string or null`

        - `subject: optional string or null`

          The provider's verified identifier for the caller; its form depends on the provider.

        - `user_agent: optional string or null`

      - `AttestedDeviceActor object`

        An attested mobile device authenticated via Apple App Attest.

        - `type: optional "attested_device_actor"`

          default: attested_device_actor

        - `external_client_id: string`

        - `kid_hash: string`

        - `ip_address: optional string or null`

        - `user_agent: optional string or null`

    - `vault_id: string`

      The vault that was updated, e.g. "vlt_01HX...".

    - `id: optional string`

      Unique identifier for the activity e.g. 'activity_abcd1234'

    - `created_at: optional string`

      When this activity occurred.

      format: date-time

    - `organization_id: optional string or null`

      Organization ID this activity is associated with

    - `organization_uuid: optional string or null`

      Organization UUID where the activity occurred. Null when the activity is not tied to an organization (for example, login and logout events or calls to the Compliance API).

    - `updated_fields: optional array of string`

      Names of the settings included in the update, e.g. "display_name", "metadata". Values are not recorded.

    - `workspace_id: optional string or null`

      Tagged ID of the workspace the vault belongs to, e.g. "wrkspc_01HX...".

  - `PlatformWebhookEndpointCreated object`

    A webhook endpoint was created.

    - `type: optional "platform_webhook_endpoint_created"`

      default: platform_webhook_endpoint_created

    - `actor: APIActor or UserActor or UnauthenticatedUserActor or 9 more`

      - `APIActor object`

        - `type: optional "api_actor"`

          default: api_actor

        - `api_key_id: string`

        - `ip_address: string`

        - `user_agent: string`

      - `UserActor object`

        - `type: optional "user_actor"`

          default: user_actor

        - `email_address: string`

          format: email

        - `ip_address: string`

        - `user_agent: string`

        - `user_id: string`

      - `UnauthenticatedUserActor object`

        - `type: optional "unauthenticated_user_actor"`

          default: unauthenticated_user_actor

        - `ip_address: string`

        - `user_agent: string`

        - `unauthenticated_email_address: optional string or null`

          format: email

      - `AnthropicActor object`

        - `type: optional "anthropic_actor"`

          default: anthropic_actor

        - `email_address: optional string or null`

          format: email

      - `SystemActor object`

        Automated background processing performed by Anthropic systems, acting
        without a user or customer credential.

        - `type: optional "system_actor"`

          default: system_actor

        - `service: optional string or null`

          Name of the automated process that performed the action, when known.

      - `AgentActor object`

        An agent acting under its own identity rather than a user's.

        - `type: optional "agent_actor"`

          default: agent_actor

        - `agent_id: string`

          The agent's ID, such as "cagt_01HX...".

      - `AdminAPIKeyActor object`

        - `type: optional "admin_api_key_actor"`

          default: admin_api_key_actor

        - `admin_api_key_id: string`

        - `ip_address: string`

        - `user_agent: string`

      - `ServiceAccountActor object`

        - `type: optional "service_account_actor"`

          default: service_account_actor

        - `ip_address: string`

        - `service_account_id: string`

        - `user_agent: string`

      - `ScimDirectorySyncActor object`

        - `type: optional "scim_directory_sync_actor"`

          default: scim_directory_sync_actor

        - `directory_id: string`

        - `workos_event_id: string`

        - `idp_connection_type: optional string or null`

      - `FederatedIdentityActor object`

        A federated external workload authenticated via a verified OIDC token.

        Carries the verified issuer, subject, and audience claims from the
        presented JWT.

        - `type: optional "federated_identity_actor"`

          default: federated_identity_actor

        - `issuer: string`

        - `subject: string`

        - `audience: optional array of string`

        - `ip_address: optional string or null`

        - `user_agent: optional string or null`

      - `FederatedActor object`

        An external identity asserted by a trusted provider — a cloud-provider
        gateway or a customer-registered federation issuer — acting without an
        Anthropic-provisioned account or service account.

        - `type: optional "federated_actor"`

          default: federated_actor

        - `provider: Aws or Azure or Gcp or Oidc`

          - `Aws object`

            Asserting party: the AWS account the organization is bound to.

            - `type: optional "aws"`

              default: aws

            - `account_id: string`

            - `signed_principal: string`

              The AWS-signed ARN of the IAM principal that requested the token.

          - `Azure object`

            Asserting party: the Azure subscription the organization is bound to.

            - `type: optional "azure"`

              default: azure

            - `subscription_id: string`

          - `Gcp object`

            Asserting party: the GCP project the organization is bound to.

            - `type: optional "gcp"`

              default: gcp

            - `project_number: string`

          - `Oidc object`

            Asserting party: a customer-registered OIDC federation issuer.

            - `type: optional "oidc"`

              default: oidc

            - `issuer: optional string or null`

              The federation issuer's URL. Null when the presented credential failed verification.

        - `ip_address: optional string or null`

        - `subject: optional string or null`

          The provider's verified identifier for the caller; its form depends on the provider.

        - `user_agent: optional string or null`

      - `AttestedDeviceActor object`

        An attested mobile device authenticated via Apple App Attest.

        - `type: optional "attested_device_actor"`

          default: attested_device_actor

        - `external_client_id: string`

        - `kid_hash: string`

        - `ip_address: optional string or null`

        - `user_agent: optional string or null`

    - `url: string`

      Always empty: the endpoint's destination URL is not recorded. Use `webhook_endpoint_id` to identify the endpoint.

    - `webhook_endpoint_id: string`

      Tagged webhook endpoint ID, e.g. "wep_01HX...".

    - `id: optional string`

      Unique identifier for the activity e.g. 'activity_abcd1234'

    - `created_at: optional string`

      When this activity occurred.

      format: date-time

    - `organization_id: optional string or null`

      Organization ID this activity is associated with

    - `organization_uuid: optional string or null`

      Organization UUID where the activity occurred. Null when the activity is not tied to an organization (for example, login and logout events or calls to the Compliance API).

    - `workspace_id: optional string or null`

      Tagged ID of the workspace the endpoint belongs to, e.g. "wrkspc_01HX...". Omitted when no workspace was recorded, as for an organization webhook endpoint, which belongs to the organization rather than a workspace.

  - `PlatformWebhookEndpointDeleted object`

    A webhook endpoint was deleted.

    - `type: optional "platform_webhook_endpoint_deleted"`

      default: platform_webhook_endpoint_deleted

    - `actor: APIActor or UserActor or UnauthenticatedUserActor or 9 more`

      - `APIActor object`

        - `type: optional "api_actor"`

          default: api_actor

        - `api_key_id: string`

        - `ip_address: string`

        - `user_agent: string`

      - `UserActor object`

        - `type: optional "user_actor"`

          default: user_actor

        - `email_address: string`

          format: email

        - `ip_address: string`

        - `user_agent: string`

        - `user_id: string`

      - `UnauthenticatedUserActor object`

        - `type: optional "unauthenticated_user_actor"`

          default: unauthenticated_user_actor

        - `ip_address: string`

        - `user_agent: string`

        - `unauthenticated_email_address: optional string or null`

          format: email

      - `AnthropicActor object`

        - `type: optional "anthropic_actor"`

          default: anthropic_actor

        - `email_address: optional string or null`

          format: email

      - `SystemActor object`

        Automated background processing performed by Anthropic systems, acting
        without a user or customer credential.

        - `type: optional "system_actor"`

          default: system_actor

        - `service: optional string or null`

          Name of the automated process that performed the action, when known.

      - `AgentActor object`

        An agent acting under its own identity rather than a user's.

        - `type: optional "agent_actor"`

          default: agent_actor

        - `agent_id: string`

          The agent's ID, such as "cagt_01HX...".

      - `AdminAPIKeyActor object`

        - `type: optional "admin_api_key_actor"`

          default: admin_api_key_actor

        - `admin_api_key_id: string`

        - `ip_address: string`

        - `user_agent: string`

      - `ServiceAccountActor object`

        - `type: optional "service_account_actor"`

          default: service_account_actor

        - `ip_address: string`

        - `service_account_id: string`

        - `user_agent: string`

      - `ScimDirectorySyncActor object`

        - `type: optional "scim_directory_sync_actor"`

          default: scim_directory_sync_actor

        - `directory_id: string`

        - `workos_event_id: string`

        - `idp_connection_type: optional string or null`

      - `FederatedIdentityActor object`

        A federated external workload authenticated via a verified OIDC token.

        Carries the verified issuer, subject, and audience claims from the
        presented JWT.

        - `type: optional "federated_identity_actor"`

          default: federated_identity_actor

        - `issuer: string`

        - `subject: string`

        - `audience: optional array of string`

        - `ip_address: optional string or null`

        - `user_agent: optional string or null`

      - `FederatedActor object`

        An external identity asserted by a trusted provider — a cloud-provider
        gateway or a customer-registered federation issuer — acting without an
        Anthropic-provisioned account or service account.

        - `type: optional "federated_actor"`

          default: federated_actor

        - `provider: Aws or Azure or Gcp or Oidc`

          - `Aws object`

            Asserting party: the AWS account the organization is bound to.

            - `type: optional "aws"`

              default: aws

            - `account_id: string`

            - `signed_principal: string`

              The AWS-signed ARN of the IAM principal that requested the token.

          - `Azure object`

            Asserting party: the Azure subscription the organization is bound to.

            - `type: optional "azure"`

              default: azure

            - `subscription_id: string`

          - `Gcp object`

            Asserting party: the GCP project the organization is bound to.

            - `type: optional "gcp"`

              default: gcp

            - `project_number: string`

          - `Oidc object`

            Asserting party: a customer-registered OIDC federation issuer.

            - `type: optional "oidc"`

              default: oidc

            - `issuer: optional string or null`

              The federation issuer's URL. Null when the presented credential failed verification.

        - `ip_address: optional string or null`

        - `subject: optional string or null`

          The provider's verified identifier for the caller; its form depends on the provider.

        - `user_agent: optional string or null`

      - `AttestedDeviceActor object`

        An attested mobile device authenticated via Apple App Attest.

        - `type: optional "attested_device_actor"`

          default: attested_device_actor

        - `external_client_id: string`

        - `kid_hash: string`

        - `ip_address: optional string or null`

        - `user_agent: optional string or null`

    - `webhook_endpoint_id: string`

      Tagged webhook endpoint ID, e.g. "wep_01HX...".

    - `id: optional string`

      Unique identifier for the activity e.g. 'activity_abcd1234'

    - `created_at: optional string`

      When this activity occurred.

      format: date-time

    - `organization_id: optional string or null`

      Organization ID this activity is associated with

    - `organization_uuid: optional string or null`

      Organization UUID where the activity occurred. Null when the activity is not tied to an organization (for example, login and logout events or calls to the Compliance API).

    - `workspace_id: optional string or null`

      Tagged ID of the workspace the endpoint belongs to, e.g. "wrkspc_01HX...". Omitted when no workspace was recorded, as for an organization webhook endpoint, which belongs to the organization rather than a workspace.

  - `PlatformWebhookEndpointSecretUpdated object`

    A webhook endpoint's signing secret was rotated. The previous secret was invalidated immediately.

    - `type: optional "platform_webhook_endpoint_secret_updated"`

      default: platform_webhook_endpoint_secret_updated

    - `actor: APIActor or UserActor or UnauthenticatedUserActor or 9 more`

      - `APIActor object`

        - `type: optional "api_actor"`

          default: api_actor

        - `api_key_id: string`

        - `ip_address: string`

        - `user_agent: string`

      - `UserActor object`

        - `type: optional "user_actor"`

          default: user_actor

        - `email_address: string`

          format: email

        - `ip_address: string`

        - `user_agent: string`

        - `user_id: string`

      - `UnauthenticatedUserActor object`

        - `type: optional "unauthenticated_user_actor"`

          default: unauthenticated_user_actor

        - `ip_address: string`

        - `user_agent: string`

        - `unauthenticated_email_address: optional string or null`

          format: email

      - `AnthropicActor object`

        - `type: optional "anthropic_actor"`

          default: anthropic_actor

        - `email_address: optional string or null`

          format: email

      - `SystemActor object`

        Automated background processing performed by Anthropic systems, acting
        without a user or customer credential.

        - `type: optional "system_actor"`

          default: system_actor

        - `service: optional string or null`

          Name of the automated process that performed the action, when known.

      - `AgentActor object`

        An agent acting under its own identity rather than a user's.

        - `type: optional "agent_actor"`

          default: agent_actor

        - `agent_id: string`

          The agent's ID, such as "cagt_01HX...".

      - `AdminAPIKeyActor object`

        - `type: optional "admin_api_key_actor"`

          default: admin_api_key_actor

        - `admin_api_key_id: string`

        - `ip_address: string`

        - `user_agent: string`

      - `ServiceAccountActor object`

        - `type: optional "service_account_actor"`

          default: service_account_actor

        - `ip_address: string`

        - `service_account_id: string`

        - `user_agent: string`

      - `ScimDirectorySyncActor object`

        - `type: optional "scim_directory_sync_actor"`

          default: scim_directory_sync_actor

        - `directory_id: string`

        - `workos_event_id: string`

        - `idp_connection_type: optional string or null`

      - `FederatedIdentityActor object`

        A federated external workload authenticated via a verified OIDC token.

        Carries the verified issuer, subject, and audience claims from the
        presented JWT.

        - `type: optional "federated_identity_actor"`

          default: federated_identity_actor

        - `issuer: string`

        - `subject: string`

        - `audience: optional array of string`

        - `ip_address: optional string or null`

        - `user_agent: optional string or null`

      - `FederatedActor object`

        An external identity asserted by a trusted provider — a cloud-provider
        gateway or a customer-registered federation issuer — acting without an
        Anthropic-provisioned account or service account.

        - `type: optional "federated_actor"`

          default: federated_actor

        - `provider: Aws or Azure or Gcp or Oidc`

          - `Aws object`

            Asserting party: the AWS account the organization is bound to.

            - `type: optional "aws"`

              default: aws

            - `account_id: string`

            - `signed_principal: string`

              The AWS-signed ARN of the IAM principal that requested the token.

          - `Azure object`

            Asserting party: the Azure subscription the organization is bound to.

            - `type: optional "azure"`

              default: azure

            - `subscription_id: string`

          - `Gcp object`

            Asserting party: the GCP project the organization is bound to.

            - `type: optional "gcp"`

              default: gcp

            - `project_number: string`

          - `Oidc object`

            Asserting party: a customer-registered OIDC federation issuer.

            - `type: optional "oidc"`

              default: oidc

            - `issuer: optional string or null`

              The federation issuer's URL. Null when the presented credential failed verification.

        - `ip_address: optional string or null`

        - `subject: optional string or null`

          The provider's verified identifier for the caller; its form depends on the provider.

        - `user_agent: optional string or null`

      - `AttestedDeviceActor object`

        An attested mobile device authenticated via Apple App Attest.

        - `type: optional "attested_device_actor"`

          default: attested_device_actor

        - `external_client_id: string`

        - `kid_hash: string`

        - `ip_address: optional string or null`

        - `user_agent: optional string or null`

    - `webhook_endpoint_id: string`

      Tagged webhook endpoint ID, e.g. "wep_01HX...".

    - `id: optional string`

      Unique identifier for the activity e.g. 'activity_abcd1234'

    - `created_at: optional string`

      When this activity occurred.

      format: date-time

    - `organization_id: optional string or null`

      Organization ID this activity is associated with

    - `organization_uuid: optional string or null`

      Organization UUID where the activity occurred. Null when the activity is not tied to an organization (for example, login and logout events or calls to the Compliance API).

    - `workspace_id: optional string or null`

      Tagged ID of the workspace the endpoint belongs to, e.g. "wrkspc_01HX...". Omitted when no workspace was recorded, as for an organization webhook endpoint, which belongs to the organization rather than a workspace.

  - `PlatformWebhookEndpointUpdated object`

    A webhook endpoint's configuration was updated.

    - `type: optional "platform_webhook_endpoint_updated"`

      default: platform_webhook_endpoint_updated

    - `actor: APIActor or UserActor or UnauthenticatedUserActor or 9 more`

      - `APIActor object`

        - `type: optional "api_actor"`

          default: api_actor

        - `api_key_id: string`

        - `ip_address: string`

        - `user_agent: string`

      - `UserActor object`

        - `type: optional "user_actor"`

          default: user_actor

        - `email_address: string`

          format: email

        - `ip_address: string`

        - `user_agent: string`

        - `user_id: string`

      - `UnauthenticatedUserActor object`

        - `type: optional "unauthenticated_user_actor"`

          default: unauthenticated_user_actor

        - `ip_address: string`

        - `user_agent: string`

        - `unauthenticated_email_address: optional string or null`

          format: email

      - `AnthropicActor object`

        - `type: optional "anthropic_actor"`

          default: anthropic_actor

        - `email_address: optional string or null`

          format: email

      - `SystemActor object`

        Automated background processing performed by Anthropic systems, acting
        without a user or customer credential.

        - `type: optional "system_actor"`

          default: system_actor

        - `service: optional string or null`

          Name of the automated process that performed the action, when known.

      - `AgentActor object`

        An agent acting under its own identity rather than a user's.

        - `type: optional "agent_actor"`

          default: agent_actor

        - `agent_id: string`

          The agent's ID, such as "cagt_01HX...".

      - `AdminAPIKeyActor object`

        - `type: optional "admin_api_key_actor"`

          default: admin_api_key_actor

        - `admin_api_key_id: string`

        - `ip_address: string`

        - `user_agent: string`

      - `ServiceAccountActor object`

        - `type: optional "service_account_actor"`

          default: service_account_actor

        - `ip_address: string`

        - `service_account_id: string`

        - `user_agent: string`

      - `ScimDirectorySyncActor object`

        - `type: optional "scim_directory_sync_actor"`

          default: scim_directory_sync_actor

        - `directory_id: string`

        - `workos_event_id: string`

        - `idp_connection_type: optional string or null`

      - `FederatedIdentityActor object`

        A federated external workload authenticated via a verified OIDC token.

        Carries the verified issuer, subject, and audience claims from the
        presented JWT.

        - `type: optional "federated_identity_actor"`

          default: federated_identity_actor

        - `issuer: string`

        - `subject: string`

        - `audience: optional array of string`

        - `ip_address: optional string or null`

        - `user_agent: optional string or null`

      - `FederatedActor object`

        An external identity asserted by a trusted provider — a cloud-provider
        gateway or a customer-registered federation issuer — acting without an
        Anthropic-provisioned account or service account.

        - `type: optional "federated_actor"`

          default: federated_actor

        - `provider: Aws or Azure or Gcp or Oidc`

          - `Aws object`

            Asserting party: the AWS account the organization is bound to.

            - `type: optional "aws"`

              default: aws

            - `account_id: string`

            - `signed_principal: string`

              The AWS-signed ARN of the IAM principal that requested the token.

          - `Azure object`

            Asserting party: the Azure subscription the organization is bound to.

            - `type: optional "azure"`

              default: azure

            - `subscription_id: string`

          - `Gcp object`

            Asserting party: the GCP project the organization is bound to.

            - `type: optional "gcp"`

              default: gcp

            - `project_number: string`

          - `Oidc object`

            Asserting party: a customer-registered OIDC federation issuer.

            - `type: optional "oidc"`

              default: oidc

            - `issuer: optional string or null`

              The federation issuer's URL. Null when the presented credential failed verification.

        - `ip_address: optional string or null`

        - `subject: optional string or null`

          The provider's verified identifier for the caller; its form depends on the provider.

        - `user_agent: optional string or null`

      - `AttestedDeviceActor object`

        An attested mobile device authenticated via Apple App Attest.

        - `type: optional "attested_device_actor"`

          default: attested_device_actor

        - `external_client_id: string`

        - `kid_hash: string`

        - `ip_address: optional string or null`

        - `user_agent: optional string or null`

    - `webhook_endpoint_id: string`

      Tagged webhook endpoint ID, e.g. "wep_01HX...".

    - `id: optional string`

      Unique identifier for the activity e.g. 'activity_abcd1234'

    - `created_at: optional string`

      When this activity occurred.

      format: date-time

    - `organization_id: optional string or null`

      Organization ID this activity is associated with

    - `organization_uuid: optional string or null`

      Organization UUID where the activity occurred. Null when the activity is not tied to an organization (for example, login and logout events or calls to the Compliance API).

    - `workspace_id: optional string or null`

      Tagged ID of the workspace the endpoint belongs to, e.g. "wrkspc_01HX...". Omitted when no workspace was recorded, as for an organization webhook endpoint, which belongs to the organization rather than a workspace.

  - `PlatformWorkspaceAnthropicHumanReviewUpdated object`

    The Anthropic human review setting of a workspace was enabled or disabled.

    - `type: optional "platform_workspace_anthropic_human_review_updated"`

      default: platform_workspace_anthropic_human_review_updated

    - `actor: APIActor or UserActor or UnauthenticatedUserActor or 9 more`

      - `APIActor object`

        - `type: optional "api_actor"`

          default: api_actor

        - `api_key_id: string`

        - `ip_address: string`

        - `user_agent: string`

      - `UserActor object`

        - `type: optional "user_actor"`

          default: user_actor

        - `email_address: string`

          format: email

        - `ip_address: string`

        - `user_agent: string`

        - `user_id: string`

      - `UnauthenticatedUserActor object`

        - `type: optional "unauthenticated_user_actor"`

          default: unauthenticated_user_actor

        - `ip_address: string`

        - `user_agent: string`

        - `unauthenticated_email_address: optional string or null`

          format: email

      - `AnthropicActor object`

        - `type: optional "anthropic_actor"`

          default: anthropic_actor

        - `email_address: optional string or null`

          format: email

      - `SystemActor object`

        Automated background processing performed by Anthropic systems, acting
        without a user or customer credential.

        - `type: optional "system_actor"`

          default: system_actor

        - `service: optional string or null`

          Name of the automated process that performed the action, when known.

      - `AgentActor object`

        An agent acting under its own identity rather than a user's.

        - `type: optional "agent_actor"`

          default: agent_actor

        - `agent_id: string`

          The agent's ID, such as "cagt_01HX...".

      - `AdminAPIKeyActor object`

        - `type: optional "admin_api_key_actor"`

          default: admin_api_key_actor

        - `admin_api_key_id: string`

        - `ip_address: string`

        - `user_agent: string`

      - `ServiceAccountActor object`

        - `type: optional "service_account_actor"`

          default: service_account_actor

        - `ip_address: string`

        - `service_account_id: string`

        - `user_agent: string`

      - `ScimDirectorySyncActor object`

        - `type: optional "scim_directory_sync_actor"`

          default: scim_directory_sync_actor

        - `directory_id: string`

        - `workos_event_id: string`

        - `idp_connection_type: optional string or null`

      - `FederatedIdentityActor object`

        A federated external workload authenticated via a verified OIDC token.

        Carries the verified issuer, subject, and audience claims from the
        presented JWT.

        - `type: optional "federated_identity_actor"`

          default: federated_identity_actor

        - `issuer: string`

        - `subject: string`

        - `audience: optional array of string`

        - `ip_address: optional string or null`

        - `user_agent: optional string or null`

      - `FederatedActor object`

        An external identity asserted by a trusted provider — a cloud-provider
        gateway or a customer-registered federation issuer — acting without an
        Anthropic-provisioned account or service account.

        - `type: optional "federated_actor"`

          default: federated_actor

        - `provider: Aws or Azure or Gcp or Oidc`

          - `Aws object`

            Asserting party: the AWS account the organization is bound to.

            - `type: optional "aws"`

              default: aws

            - `account_id: string`

            - `signed_principal: string`

              The AWS-signed ARN of the IAM principal that requested the token.

          - `Azure object`

            Asserting party: the Azure subscription the organization is bound to.

            - `type: optional "azure"`

              default: azure

            - `subscription_id: string`

          - `Gcp object`

            Asserting party: the GCP project the organization is bound to.

            - `type: optional "gcp"`

              default: gcp

            - `project_number: string`

          - `Oidc object`

            Asserting party: a customer-registered OIDC federation issuer.

            - `type: optional "oidc"`

              default: oidc

            - `issuer: optional string or null`

              The federation issuer's URL. Null when the presented credential failed verification.

        - `ip_address: optional string or null`

        - `subject: optional string or null`

          The provider's verified identifier for the caller; its form depends on the provider.

        - `user_agent: optional string or null`

      - `AttestedDeviceActor object`

        An attested mobile device authenticated via Apple App Attest.

        - `type: optional "attested_device_actor"`

          default: attested_device_actor

        - `external_client_id: string`

        - `kid_hash: string`

        - `ip_address: optional string or null`

        - `user_agent: optional string or null`

    - `workspace_id: string`

      Tagged ID of the workspace

    - `id: optional string`

      Unique identifier for the activity e.g. 'activity_abcd1234'

    - `created_at: optional string`

      When this activity occurred.

      format: date-time

    - `current_value: optional boolean or null`

      Whether the workspace's Anthropic human review setting is enabled immediately after this change

    - `organization_id: optional string or null`

      Organization ID this activity is associated with

    - `organization_uuid: optional string or null`

      Organization UUID where the activity occurred. Null when the activity is not tied to an organization (for example, login and logout events or calls to the Compliance API).

    - `previous_value: optional boolean or null`

      Whether the workspace's Anthropic human review setting was enabled immediately before this change

  - `PlatformWorkspaceArchived object`

    A workspace was archived.

    - `type: optional "platform_workspace_archived"`

      default: platform_workspace_archived

    - `actor: APIActor or UserActor or UnauthenticatedUserActor or 9 more`

      - `APIActor object`

        - `type: optional "api_actor"`

          default: api_actor

        - `api_key_id: string`

        - `ip_address: string`

        - `user_agent: string`

      - `UserActor object`

        - `type: optional "user_actor"`

          default: user_actor

        - `email_address: string`

          format: email

        - `ip_address: string`

        - `user_agent: string`

        - `user_id: string`

      - `UnauthenticatedUserActor object`

        - `type: optional "unauthenticated_user_actor"`

          default: unauthenticated_user_actor

        - `ip_address: string`

        - `user_agent: string`

        - `unauthenticated_email_address: optional string or null`

          format: email

      - `AnthropicActor object`

        - `type: optional "anthropic_actor"`

          default: anthropic_actor

        - `email_address: optional string or null`

          format: email

      - `SystemActor object`

        Automated background processing performed by Anthropic systems, acting
        without a user or customer credential.

        - `type: optional "system_actor"`

          default: system_actor

        - `service: optional string or null`

          Name of the automated process that performed the action, when known.

      - `AgentActor object`

        An agent acting under its own identity rather than a user's.

        - `type: optional "agent_actor"`

          default: agent_actor

        - `agent_id: string`

          The agent's ID, such as "cagt_01HX...".

      - `AdminAPIKeyActor object`

        - `type: optional "admin_api_key_actor"`

          default: admin_api_key_actor

        - `admin_api_key_id: string`

        - `ip_address: string`

        - `user_agent: string`

      - `ServiceAccountActor object`

        - `type: optional "service_account_actor"`

          default: service_account_actor

        - `ip_address: string`

        - `service_account_id: string`

        - `user_agent: string`

      - `ScimDirectorySyncActor object`

        - `type: optional "scim_directory_sync_actor"`

          default: scim_directory_sync_actor

        - `directory_id: string`

        - `workos_event_id: string`

        - `idp_connection_type: optional string or null`

      - `FederatedIdentityActor object`

        A federated external workload authenticated via a verified OIDC token.

        Carries the verified issuer, subject, and audience claims from the
        presented JWT.

        - `type: optional "federated_identity_actor"`

          default: federated_identity_actor

        - `issuer: string`

        - `subject: string`

        - `audience: optional array of string`

        - `ip_address: optional string or null`

        - `user_agent: optional string or null`

      - `FederatedActor object`

        An external identity asserted by a trusted provider — a cloud-provider
        gateway or a customer-registered federation issuer — acting without an
        Anthropic-provisioned account or service account.

        - `type: optional "federated_actor"`

          default: federated_actor

        - `provider: Aws or Azure or Gcp or Oidc`

          - `Aws object`

            Asserting party: the AWS account the organization is bound to.

            - `type: optional "aws"`

              default: aws

            - `account_id: string`

            - `signed_principal: string`

              The AWS-signed ARN of the IAM principal that requested the token.

          - `Azure object`

            Asserting party: the Azure subscription the organization is bound to.

            - `type: optional "azure"`

              default: azure

            - `subscription_id: string`

          - `Gcp object`

            Asserting party: the GCP project the organization is bound to.

            - `type: optional "gcp"`

              default: gcp

            - `project_number: string`

          - `Oidc object`

            Asserting party: a customer-registered OIDC federation issuer.

            - `type: optional "oidc"`

              default: oidc

            - `issuer: optional string or null`

              The federation issuer's URL. Null when the presented credential failed verification.

        - `ip_address: optional string or null`

        - `subject: optional string or null`

          The provider's verified identifier for the caller; its form depends on the provider.

        - `user_agent: optional string or null`

      - `AttestedDeviceActor object`

        An attested mobile device authenticated via Apple App Attest.

        - `type: optional "attested_device_actor"`

          default: attested_device_actor

        - `external_client_id: string`

        - `kid_hash: string`

        - `ip_address: optional string or null`

        - `user_agent: optional string or null`

    - `workspace_id: string`

      Tagged ID of the archived workspace

    - `id: optional string`

      Unique identifier for the activity e.g. 'activity_abcd1234'

    - `created_at: optional string`

      When this activity occurred.

      format: date-time

    - `organization_id: optional string or null`

      Organization ID this activity is associated with

    - `organization_uuid: optional string or null`

      Organization UUID where the activity occurred. Null when the activity is not tied to an organization (for example, login and logout events or calls to the Compliance API).

  - `PlatformWorkspaceCreated object`

    A workspace was created.

    - `type: optional "platform_workspace_created"`

      default: platform_workspace_created

    - `actor: APIActor or UserActor or UnauthenticatedUserActor or 9 more`

      - `APIActor object`

        - `type: optional "api_actor"`

          default: api_actor

        - `api_key_id: string`

        - `ip_address: string`

        - `user_agent: string`

      - `UserActor object`

        - `type: optional "user_actor"`

          default: user_actor

        - `email_address: string`

          format: email

        - `ip_address: string`

        - `user_agent: string`

        - `user_id: string`

      - `UnauthenticatedUserActor object`

        - `type: optional "unauthenticated_user_actor"`

          default: unauthenticated_user_actor

        - `ip_address: string`

        - `user_agent: string`

        - `unauthenticated_email_address: optional string or null`

          format: email

      - `AnthropicActor object`

        - `type: optional "anthropic_actor"`

          default: anthropic_actor

        - `email_address: optional string or null`

          format: email

      - `SystemActor object`

        Automated background processing performed by Anthropic systems, acting
        without a user or customer credential.

        - `type: optional "system_actor"`

          default: system_actor

        - `service: optional string or null`

          Name of the automated process that performed the action, when known.

      - `AgentActor object`

        An agent acting under its own identity rather than a user's.

        - `type: optional "agent_actor"`

          default: agent_actor

        - `agent_id: string`

          The agent's ID, such as "cagt_01HX...".

      - `AdminAPIKeyActor object`

        - `type: optional "admin_api_key_actor"`

          default: admin_api_key_actor

        - `admin_api_key_id: string`

        - `ip_address: string`

        - `user_agent: string`

      - `ServiceAccountActor object`

        - `type: optional "service_account_actor"`

          default: service_account_actor

        - `ip_address: string`

        - `service_account_id: string`

        - `user_agent: string`

      - `ScimDirectorySyncActor object`

        - `type: optional "scim_directory_sync_actor"`

          default: scim_directory_sync_actor

        - `directory_id: string`

        - `workos_event_id: string`

        - `idp_connection_type: optional string or null`

      - `FederatedIdentityActor object`

        A federated external workload authenticated via a verified OIDC token.

        Carries the verified issuer, subject, and audience claims from the
        presented JWT.

        - `type: optional "federated_identity_actor"`

          default: federated_identity_actor

        - `issuer: string`

        - `subject: string`

        - `audience: optional array of string`

        - `ip_address: optional string or null`

        - `user_agent: optional string or null`

      - `FederatedActor object`

        An external identity asserted by a trusted provider — a cloud-provider
        gateway or a customer-registered federation issuer — acting without an
        Anthropic-provisioned account or service account.

        - `type: optional "federated_actor"`

          default: federated_actor

        - `provider: Aws or Azure or Gcp or Oidc`

          - `Aws object`

            Asserting party: the AWS account the organization is bound to.

            - `type: optional "aws"`

              default: aws

            - `account_id: string`

            - `signed_principal: string`

              The AWS-signed ARN of the IAM principal that requested the token.

          - `Azure object`

            Asserting party: the Azure subscription the organization is bound to.

            - `type: optional "azure"`

              default: azure

            - `subscription_id: string`

          - `Gcp object`

            Asserting party: the GCP project the organization is bound to.

            - `type: optional "gcp"`

              default: gcp

            - `project_number: string`

          - `Oidc object`

            Asserting party: a customer-registered OIDC federation issuer.

            - `type: optional "oidc"`

              default: oidc

            - `issuer: optional string or null`

              The federation issuer's URL. Null when the presented credential failed verification.

        - `ip_address: optional string or null`

        - `subject: optional string or null`

          The provider's verified identifier for the caller; its form depends on the provider.

        - `user_agent: optional string or null`

      - `AttestedDeviceActor object`

        An attested mobile device authenticated via Apple App Attest.

        - `type: optional "attested_device_actor"`

          default: attested_device_actor

        - `external_client_id: string`

        - `kid_hash: string`

        - `ip_address: optional string or null`

        - `user_agent: optional string or null`

    - `workspace_id: string`

      Tagged ID of the created workspace

    - `id: optional string`

      Unique identifier for the activity e.g. 'activity_abcd1234'

    - `allowed_inference_geos: optional string or null`

      Inference geos the workspace allows, as a comma-separated list such as "global,us", or "unrestricted" when every geo is allowed

    - `created_at: optional string`

      When this activity occurred.

      format: date-time

    - `default_inference_geo: optional string or null`

      Inference geo the workspace uses when a request does not specify one

    - `display_color: optional string or null`

      Display color of the workspace, as a hex code such as "#ACA1CC"

    - `external_key_id: optional string or null`

      Tagged ID of the customer-managed encryption key the workspace uses; absent when it has none

    - `name: optional string or null`

      Name of the workspace

    - `organization_id: optional string or null`

      Organization ID this activity is associated with

    - `organization_uuid: optional string or null`

      Organization UUID where the activity occurred. Null when the activity is not tied to an organization (for example, login and logout events or calls to the Compliance API).

    - `source: optional "claude_code_sign_in" or "unspecified" or null`

      `claude_code_sign_in` when the workspace was created automatically because the actor signed in to Claude Code; absent otherwise

      - `"claude_code_sign_in"`

      - `"unspecified"`

    - `tag_count: optional number or null`

      Number of tags the workspace was created with; tag keys and values are never recorded

  - `PlatformWorkspaceExternalStorageAttached object`

    External Storage was attached to a workspace. Once the attach takes effect, the prompts and completions Anthropic retains from the workspace go to the storage's bucket.

    - `type: optional "platform_workspace_external_storage_attached"`

      default: platform_workspace_external_storage_attached

    - `actor: APIActor or UserActor or UnauthenticatedUserActor or 9 more`

      - `APIActor object`

        - `type: optional "api_actor"`

          default: api_actor

        - `api_key_id: string`

        - `ip_address: string`

        - `user_agent: string`

      - `UserActor object`

        - `type: optional "user_actor"`

          default: user_actor

        - `email_address: string`

          format: email

        - `ip_address: string`

        - `user_agent: string`

        - `user_id: string`

      - `UnauthenticatedUserActor object`

        - `type: optional "unauthenticated_user_actor"`

          default: unauthenticated_user_actor

        - `ip_address: string`

        - `user_agent: string`

        - `unauthenticated_email_address: optional string or null`

          format: email

      - `AnthropicActor object`

        - `type: optional "anthropic_actor"`

          default: anthropic_actor

        - `email_address: optional string or null`

          format: email

      - `SystemActor object`

        Automated background processing performed by Anthropic systems, acting
        without a user or customer credential.

        - `type: optional "system_actor"`

          default: system_actor

        - `service: optional string or null`

          Name of the automated process that performed the action, when known.

      - `AgentActor object`

        An agent acting under its own identity rather than a user's.

        - `type: optional "agent_actor"`

          default: agent_actor

        - `agent_id: string`

          The agent's ID, such as "cagt_01HX...".

      - `AdminAPIKeyActor object`

        - `type: optional "admin_api_key_actor"`

          default: admin_api_key_actor

        - `admin_api_key_id: string`

        - `ip_address: string`

        - `user_agent: string`

      - `ServiceAccountActor object`

        - `type: optional "service_account_actor"`

          default: service_account_actor

        - `ip_address: string`

        - `service_account_id: string`

        - `user_agent: string`

      - `ScimDirectorySyncActor object`

        - `type: optional "scim_directory_sync_actor"`

          default: scim_directory_sync_actor

        - `directory_id: string`

        - `workos_event_id: string`

        - `idp_connection_type: optional string or null`

      - `FederatedIdentityActor object`

        A federated external workload authenticated via a verified OIDC token.

        Carries the verified issuer, subject, and audience claims from the
        presented JWT.

        - `type: optional "federated_identity_actor"`

          default: federated_identity_actor

        - `issuer: string`

        - `subject: string`

        - `audience: optional array of string`

        - `ip_address: optional string or null`

        - `user_agent: optional string or null`

      - `FederatedActor object`

        An external identity asserted by a trusted provider — a cloud-provider
        gateway or a customer-registered federation issuer — acting without an
        Anthropic-provisioned account or service account.

        - `type: optional "federated_actor"`

          default: federated_actor

        - `provider: Aws or Azure or Gcp or Oidc`

          - `Aws object`

            Asserting party: the AWS account the organization is bound to.

            - `type: optional "aws"`

              default: aws

            - `account_id: string`

            - `signed_principal: string`

              The AWS-signed ARN of the IAM principal that requested the token.

          - `Azure object`

            Asserting party: the Azure subscription the organization is bound to.

            - `type: optional "azure"`

              default: azure

            - `subscription_id: string`

          - `Gcp object`

            Asserting party: the GCP project the organization is bound to.

            - `type: optional "gcp"`

              default: gcp

            - `project_number: string`

          - `Oidc object`

            Asserting party: a customer-registered OIDC federation issuer.

            - `type: optional "oidc"`

              default: oidc

            - `issuer: optional string or null`

              The federation issuer's URL. Null when the presented credential failed verification.

        - `ip_address: optional string or null`

        - `subject: optional string or null`

          The provider's verified identifier for the caller; its form depends on the provider.

        - `user_agent: optional string or null`

      - `AttestedDeviceActor object`

        An attested mobile device authenticated via Apple App Attest.

        - `type: optional "attested_device_actor"`

          default: attested_device_actor

        - `external_client_id: string`

        - `kid_hash: string`

        - `ip_address: optional string or null`

        - `user_agent: optional string or null`

    - `external_storage_id: string`

      Tagged ID of the attached External Storage

    - `workspace_id: string`

      Tagged ID of the workspace

    - `id: optional string`

      Unique identifier for the activity e.g. 'activity_abcd1234'

    - `created_at: optional string`

      When this activity occurred.

      format: date-time

    - `organization_id: optional string or null`

      Organization ID this activity is associated with

    - `organization_uuid: optional string or null`

      Organization UUID where the activity occurred. Null when the activity is not tied to an organization (for example, login and logout events or calls to the Compliance API).

  - `PlatformWorkspaceExternalStorageDetached object`

    External Storage was detached from a workspace, by an update that cleared or changed the workspace's storage, or by archiving the workspace.

    - `type: optional "platform_workspace_external_storage_detached"`

      default: platform_workspace_external_storage_detached

    - `actor: APIActor or UserActor or UnauthenticatedUserActor or 9 more`

      - `APIActor object`

        - `type: optional "api_actor"`

          default: api_actor

        - `api_key_id: string`

        - `ip_address: string`

        - `user_agent: string`

      - `UserActor object`

        - `type: optional "user_actor"`

          default: user_actor

        - `email_address: string`

          format: email

        - `ip_address: string`

        - `user_agent: string`

        - `user_id: string`

      - `UnauthenticatedUserActor object`

        - `type: optional "unauthenticated_user_actor"`

          default: unauthenticated_user_actor

        - `ip_address: string`

        - `user_agent: string`

        - `unauthenticated_email_address: optional string or null`

          format: email

      - `AnthropicActor object`

        - `type: optional "anthropic_actor"`

          default: anthropic_actor

        - `email_address: optional string or null`

          format: email

      - `SystemActor object`

        Automated background processing performed by Anthropic systems, acting
        without a user or customer credential.

        - `type: optional "system_actor"`

          default: system_actor

        - `service: optional string or null`

          Name of the automated process that performed the action, when known.

      - `AgentActor object`

        An agent acting under its own identity rather than a user's.

        - `type: optional "agent_actor"`

          default: agent_actor

        - `agent_id: string`

          The agent's ID, such as "cagt_01HX...".

      - `AdminAPIKeyActor object`

        - `type: optional "admin_api_key_actor"`

          default: admin_api_key_actor

        - `admin_api_key_id: string`

        - `ip_address: string`

        - `user_agent: string`

      - `ServiceAccountActor object`

        - `type: optional "service_account_actor"`

          default: service_account_actor

        - `ip_address: string`

        - `service_account_id: string`

        - `user_agent: string`

      - `ScimDirectorySyncActor object`

        - `type: optional "scim_directory_sync_actor"`

          default: scim_directory_sync_actor

        - `directory_id: string`

        - `workos_event_id: string`

        - `idp_connection_type: optional string or null`

      - `FederatedIdentityActor object`

        A federated external workload authenticated via a verified OIDC token.

        Carries the verified issuer, subject, and audience claims from the
        presented JWT.

        - `type: optional "federated_identity_actor"`

          default: federated_identity_actor

        - `issuer: string`

        - `subject: string`

        - `audience: optional array of string`

        - `ip_address: optional string or null`

        - `user_agent: optional string or null`

      - `FederatedActor object`

        An external identity asserted by a trusted provider — a cloud-provider
        gateway or a customer-registered federation issuer — acting without an
        Anthropic-provisioned account or service account.

        - `type: optional "federated_actor"`

          default: federated_actor

        - `provider: Aws or Azure or Gcp or Oidc`

          - `Aws object`

            Asserting party: the AWS account the organization is bound to.

            - `type: optional "aws"`

              default: aws

            - `account_id: string`

            - `signed_principal: string`

              The AWS-signed ARN of the IAM principal that requested the token.

          - `Azure object`

            Asserting party: the Azure subscription the organization is bound to.

            - `type: optional "azure"`

              default: azure

            - `subscription_id: string`

          - `Gcp object`

            Asserting party: the GCP project the organization is bound to.

            - `type: optional "gcp"`

              default: gcp

            - `project_number: string`

          - `Oidc object`

            Asserting party: a customer-registered OIDC federation issuer.

            - `type: optional "oidc"`

              default: oidc

            - `issuer: optional string or null`

              The federation issuer's URL. Null when the presented credential failed verification.

        - `ip_address: optional string or null`

        - `subject: optional string or null`

          The provider's verified identifier for the caller; its form depends on the provider.

        - `user_agent: optional string or null`

      - `AttestedDeviceActor object`

        An attested mobile device authenticated via Apple App Attest.

        - `type: optional "attested_device_actor"`

          default: attested_device_actor

        - `external_client_id: string`

        - `kid_hash: string`

        - `ip_address: optional string or null`

        - `user_agent: optional string or null`

    - `external_storage_id: string`

      Tagged ID of the detached External Storage

    - `workspace_id: string`

      Tagged ID of the workspace

    - `id: optional string`

      Unique identifier for the activity e.g. 'activity_abcd1234'

    - `created_at: optional string`

      When this activity occurred.

      format: date-time

    - `organization_id: optional string or null`

      Organization ID this activity is associated with

    - `organization_uuid: optional string or null`

      Organization UUID where the activity occurred. Null when the activity is not tied to an organization (for example, login and logout events or calls to the Compliance API).

  - `PlatformWorkspaceInferenceDataRetentionDisabled object`

    The zero data retention override was disabled for a workspace.

    - `type: optional "platform_workspace_inference_data_retention_disabled"`

      default: platform_workspace_inference_data_retention_disabled

    - `actor: APIActor or UserActor or UnauthenticatedUserActor or 9 more`

      - `APIActor object`

        - `type: optional "api_actor"`

          default: api_actor

        - `api_key_id: string`

        - `ip_address: string`

        - `user_agent: string`

      - `UserActor object`

        - `type: optional "user_actor"`

          default: user_actor

        - `email_address: string`

          format: email

        - `ip_address: string`

        - `user_agent: string`

        - `user_id: string`

      - `UnauthenticatedUserActor object`

        - `type: optional "unauthenticated_user_actor"`

          default: unauthenticated_user_actor

        - `ip_address: string`

        - `user_agent: string`

        - `unauthenticated_email_address: optional string or null`

          format: email

      - `AnthropicActor object`

        - `type: optional "anthropic_actor"`

          default: anthropic_actor

        - `email_address: optional string or null`

          format: email

      - `SystemActor object`

        Automated background processing performed by Anthropic systems, acting
        without a user or customer credential.

        - `type: optional "system_actor"`

          default: system_actor

        - `service: optional string or null`

          Name of the automated process that performed the action, when known.

      - `AgentActor object`

        An agent acting under its own identity rather than a user's.

        - `type: optional "agent_actor"`

          default: agent_actor

        - `agent_id: string`

          The agent's ID, such as "cagt_01HX...".

      - `AdminAPIKeyActor object`

        - `type: optional "admin_api_key_actor"`

          default: admin_api_key_actor

        - `admin_api_key_id: string`

        - `ip_address: string`

        - `user_agent: string`

      - `ServiceAccountActor object`

        - `type: optional "service_account_actor"`

          default: service_account_actor

        - `ip_address: string`

        - `service_account_id: string`

        - `user_agent: string`

      - `ScimDirectorySyncActor object`

        - `type: optional "scim_directory_sync_actor"`

          default: scim_directory_sync_actor

        - `directory_id: string`

        - `workos_event_id: string`

        - `idp_connection_type: optional string or null`

      - `FederatedIdentityActor object`

        A federated external workload authenticated via a verified OIDC token.

        Carries the verified issuer, subject, and audience claims from the
        presented JWT.

        - `type: optional "federated_identity_actor"`

          default: federated_identity_actor

        - `issuer: string`

        - `subject: string`

        - `audience: optional array of string`

        - `ip_address: optional string or null`

        - `user_agent: optional string or null`

      - `FederatedActor object`

        An external identity asserted by a trusted provider — a cloud-provider
        gateway or a customer-registered federation issuer — acting without an
        Anthropic-provisioned account or service account.

        - `type: optional "federated_actor"`

          default: federated_actor

        - `provider: Aws or Azure or Gcp or Oidc`

          - `Aws object`

            Asserting party: the AWS account the organization is bound to.

            - `type: optional "aws"`

              default: aws

            - `account_id: string`

            - `signed_principal: string`

              The AWS-signed ARN of the IAM principal that requested the token.

          - `Azure object`

            Asserting party: the Azure subscription the organization is bound to.

            - `type: optional "azure"`

              default: azure

            - `subscription_id: string`

          - `Gcp object`

            Asserting party: the GCP project the organization is bound to.

            - `type: optional "gcp"`

              default: gcp

            - `project_number: string`

          - `Oidc object`

            Asserting party: a customer-registered OIDC federation issuer.

            - `type: optional "oidc"`

              default: oidc

            - `issuer: optional string or null`

              The federation issuer's URL. Null when the presented credential failed verification.

        - `ip_address: optional string or null`

        - `subject: optional string or null`

          The provider's verified identifier for the caller; its form depends on the provider.

        - `user_agent: optional string or null`

      - `AttestedDeviceActor object`

        An attested mobile device authenticated via Apple App Attest.

        - `type: optional "attested_device_actor"`

          default: attested_device_actor

        - `external_client_id: string`

        - `kid_hash: string`

        - `ip_address: optional string or null`

        - `user_agent: optional string or null`

    - `workspace_id: string`

      Tagged ID of the workspace

    - `id: optional string`

      Unique identifier for the activity e.g. 'activity_abcd1234'

    - `created_at: optional string`

      When this activity occurred.

      format: date-time

    - `organization_id: optional string or null`

      Organization ID this activity is associated with

    - `organization_uuid: optional string or null`

      Organization UUID where the activity occurred. Null when the activity is not tied to an organization (for example, login and logout events or calls to the Compliance API).

    - `previous_value: optional boolean or null`

      Override state immediately before this change

  - `PlatformWorkspaceInferenceDataRetentionEnabled object`

    The zero data retention override was enabled for a workspace.

    - `type: optional "platform_workspace_inference_data_retention_enabled"`

      default: platform_workspace_inference_data_retention_enabled

    - `actor: APIActor or UserActor or UnauthenticatedUserActor or 9 more`

      - `APIActor object`

        - `type: optional "api_actor"`

          default: api_actor

        - `api_key_id: string`

        - `ip_address: string`

        - `user_agent: string`

      - `UserActor object`

        - `type: optional "user_actor"`

          default: user_actor

        - `email_address: string`

          format: email

        - `ip_address: string`

        - `user_agent: string`

        - `user_id: string`

      - `UnauthenticatedUserActor object`

        - `type: optional "unauthenticated_user_actor"`

          default: unauthenticated_user_actor

        - `ip_address: string`

        - `user_agent: string`

        - `unauthenticated_email_address: optional string or null`

          format: email

      - `AnthropicActor object`

        - `type: optional "anthropic_actor"`

          default: anthropic_actor

        - `email_address: optional string or null`

          format: email

      - `SystemActor object`

        Automated background processing performed by Anthropic systems, acting
        without a user or customer credential.

        - `type: optional "system_actor"`

          default: system_actor

        - `service: optional string or null`

          Name of the automated process that performed the action, when known.

      - `AgentActor object`

        An agent acting under its own identity rather than a user's.

        - `type: optional "agent_actor"`

          default: agent_actor

        - `agent_id: string`

          The agent's ID, such as "cagt_01HX...".

      - `AdminAPIKeyActor object`

        - `type: optional "admin_api_key_actor"`

          default: admin_api_key_actor

        - `admin_api_key_id: string`

        - `ip_address: string`

        - `user_agent: string`

      - `ServiceAccountActor object`

        - `type: optional "service_account_actor"`

          default: service_account_actor

        - `ip_address: string`

        - `service_account_id: string`

        - `user_agent: string`

      - `ScimDirectorySyncActor object`

        - `type: optional "scim_directory_sync_actor"`

          default: scim_directory_sync_actor

        - `directory_id: string`

        - `workos_event_id: string`

        - `idp_connection_type: optional string or null`

      - `FederatedIdentityActor object`

        A federated external workload authenticated via a verified OIDC token.

        Carries the verified issuer, subject, and audience claims from the
        presented JWT.

        - `type: optional "federated_identity_actor"`

          default: federated_identity_actor

        - `issuer: string`

        - `subject: string`

        - `audience: optional array of string`

        - `ip_address: optional string or null`

        - `user_agent: optional string or null`

      - `FederatedActor object`

        An external identity asserted by a trusted provider — a cloud-provider
        gateway or a customer-registered federation issuer — acting without an
        Anthropic-provisioned account or service account.

        - `type: optional "federated_actor"`

          default: federated_actor

        - `provider: Aws or Azure or Gcp or Oidc`

          - `Aws object`

            Asserting party: the AWS account the organization is bound to.

            - `type: optional "aws"`

              default: aws

            - `account_id: string`

            - `signed_principal: string`

              The AWS-signed ARN of the IAM principal that requested the token.

          - `Azure object`

            Asserting party: the Azure subscription the organization is bound to.

            - `type: optional "azure"`

              default: azure

            - `subscription_id: string`

          - `Gcp object`

            Asserting party: the GCP project the organization is bound to.

            - `type: optional "gcp"`

              default: gcp

            - `project_number: string`

          - `Oidc object`

            Asserting party: a customer-registered OIDC federation issuer.

            - `type: optional "oidc"`

              default: oidc

            - `issuer: optional string or null`

              The federation issuer's URL. Null when the presented credential failed verification.

        - `ip_address: optional string or null`

        - `subject: optional string or null`

          The provider's verified identifier for the caller; its form depends on the provider.

        - `user_agent: optional string or null`

      - `AttestedDeviceActor object`

        An attested mobile device authenticated via Apple App Attest.

        - `type: optional "attested_device_actor"`

          default: attested_device_actor

        - `external_client_id: string`

        - `kid_hash: string`

        - `ip_address: optional string or null`

        - `user_agent: optional string or null`

    - `workspace_id: string`

      Tagged ID of the workspace

    - `id: optional string`

      Unique identifier for the activity e.g. 'activity_abcd1234'

    - `created_at: optional string`

      When this activity occurred.

      format: date-time

    - `organization_id: optional string or null`

      Organization ID this activity is associated with

    - `organization_uuid: optional string or null`

      Organization UUID where the activity occurred. Null when the activity is not tied to an organization (for example, login and logout events or calls to the Compliance API).

    - `previous_value: optional boolean or null`

      Override state immediately before this change

  - `PlatformWorkspaceMemberAdded object`

    A member was added to a workspace.

    - `type: optional "platform_workspace_member_added"`

      default: platform_workspace_member_added

    - `actor: APIActor or UserActor or UnauthenticatedUserActor or 9 more`

      - `APIActor object`

        - `type: optional "api_actor"`

          default: api_actor

        - `api_key_id: string`

        - `ip_address: string`

        - `user_agent: string`

      - `UserActor object`

        - `type: optional "user_actor"`

          default: user_actor

        - `email_address: string`

          format: email

        - `ip_address: string`

        - `user_agent: string`

        - `user_id: string`

      - `UnauthenticatedUserActor object`

        - `type: optional "unauthenticated_user_actor"`

          default: unauthenticated_user_actor

        - `ip_address: string`

        - `user_agent: string`

        - `unauthenticated_email_address: optional string or null`

          format: email

      - `AnthropicActor object`

        - `type: optional "anthropic_actor"`

          default: anthropic_actor

        - `email_address: optional string or null`

          format: email

      - `SystemActor object`

        Automated background processing performed by Anthropic systems, acting
        without a user or customer credential.

        - `type: optional "system_actor"`

          default: system_actor

        - `service: optional string or null`

          Name of the automated process that performed the action, when known.

      - `AgentActor object`

        An agent acting under its own identity rather than a user's.

        - `type: optional "agent_actor"`

          default: agent_actor

        - `agent_id: string`

          The agent's ID, such as "cagt_01HX...".

      - `AdminAPIKeyActor object`

        - `type: optional "admin_api_key_actor"`

          default: admin_api_key_actor

        - `admin_api_key_id: string`

        - `ip_address: string`

        - `user_agent: string`

      - `ServiceAccountActor object`

        - `type: optional "service_account_actor"`

          default: service_account_actor

        - `ip_address: string`

        - `service_account_id: string`

        - `user_agent: string`

      - `ScimDirectorySyncActor object`

        - `type: optional "scim_directory_sync_actor"`

          default: scim_directory_sync_actor

        - `directory_id: string`

        - `workos_event_id: string`

        - `idp_connection_type: optional string or null`

      - `FederatedIdentityActor object`

        A federated external workload authenticated via a verified OIDC token.

        Carries the verified issuer, subject, and audience claims from the
        presented JWT.

        - `type: optional "federated_identity_actor"`

          default: federated_identity_actor

        - `issuer: string`

        - `subject: string`

        - `audience: optional array of string`

        - `ip_address: optional string or null`

        - `user_agent: optional string or null`

      - `FederatedActor object`

        An external identity asserted by a trusted provider — a cloud-provider
        gateway or a customer-registered federation issuer — acting without an
        Anthropic-provisioned account or service account.

        - `type: optional "federated_actor"`

          default: federated_actor

        - `provider: Aws or Azure or Gcp or Oidc`

          - `Aws object`

            Asserting party: the AWS account the organization is bound to.

            - `type: optional "aws"`

              default: aws

            - `account_id: string`

            - `signed_principal: string`

              The AWS-signed ARN of the IAM principal that requested the token.

          - `Azure object`

            Asserting party: the Azure subscription the organization is bound to.

            - `type: optional "azure"`

              default: azure

            - `subscription_id: string`

          - `Gcp object`

            Asserting party: the GCP project the organization is bound to.

            - `type: optional "gcp"`

              default: gcp

            - `project_number: string`

          - `Oidc object`

            Asserting party: a customer-registered OIDC federation issuer.

            - `type: optional "oidc"`

              default: oidc

            - `issuer: optional string or null`

              The federation issuer's URL. Null when the presented credential failed verification.

        - `ip_address: optional string or null`

        - `subject: optional string or null`

          The provider's verified identifier for the caller; its form depends on the provider.

        - `user_agent: optional string or null`

      - `AttestedDeviceActor object`

        An attested mobile device authenticated via Apple App Attest.

        - `type: optional "attested_device_actor"`

          default: attested_device_actor

        - `external_client_id: string`

        - `kid_hash: string`

        - `ip_address: optional string or null`

        - `user_agent: optional string or null`

    - `user_id: string`

      Tagged ID of the added member

    - `workspace_id: string`

      Tagged ID of the workspace

    - `id: optional string`

      Unique identifier for the activity e.g. 'activity_abcd1234'

    - `created_at: optional string`

      When this activity occurred.

      format: date-time

    - `organization_id: optional string or null`

      Organization ID this activity is associated with

    - `organization_uuid: optional string or null`

      Organization UUID where the activity occurred. Null when the activity is not tied to an organization (for example, login and logout events or calls to the Compliance API).

    - `source: optional "claude_code_sign_in" or "unspecified" or null`

      `claude_code_sign_in` when the member was added automatically because they signed in to Claude Code; absent otherwise

      - `"claude_code_sign_in"`

      - `"unspecified"`

  - `PlatformWorkspaceMemberRemoved object`

    A member was removed from a workspace.

    - `type: optional "platform_workspace_member_removed"`

      default: platform_workspace_member_removed

    - `actor: APIActor or UserActor or UnauthenticatedUserActor or 9 more`

      - `APIActor object`

        - `type: optional "api_actor"`

          default: api_actor

        - `api_key_id: string`

        - `ip_address: string`

        - `user_agent: string`

      - `UserActor object`

        - `type: optional "user_actor"`

          default: user_actor

        - `email_address: string`

          format: email

        - `ip_address: string`

        - `user_agent: string`

        - `user_id: string`

      - `UnauthenticatedUserActor object`

        - `type: optional "unauthenticated_user_actor"`

          default: unauthenticated_user_actor

        - `ip_address: string`

        - `user_agent: string`

        - `unauthenticated_email_address: optional string or null`

          format: email

      - `AnthropicActor object`

        - `type: optional "anthropic_actor"`

          default: anthropic_actor

        - `email_address: optional string or null`

          format: email

      - `SystemActor object`

        Automated background processing performed by Anthropic systems, acting
        without a user or customer credential.

        - `type: optional "system_actor"`

          default: system_actor

        - `service: optional string or null`

          Name of the automated process that performed the action, when known.

      - `AgentActor object`

        An agent acting under its own identity rather than a user's.

        - `type: optional "agent_actor"`

          default: agent_actor

        - `agent_id: string`

          The agent's ID, such as "cagt_01HX...".

      - `AdminAPIKeyActor object`

        - `type: optional "admin_api_key_actor"`

          default: admin_api_key_actor

        - `admin_api_key_id: string`

        - `ip_address: string`

        - `user_agent: string`

      - `ServiceAccountActor object`

        - `type: optional "service_account_actor"`

          default: service_account_actor

        - `ip_address: string`

        - `service_account_id: string`

        - `user_agent: string`

      - `ScimDirectorySyncActor object`

        - `type: optional "scim_directory_sync_actor"`

          default: scim_directory_sync_actor

        - `directory_id: string`

        - `workos_event_id: string`

        - `idp_connection_type: optional string or null`

      - `FederatedIdentityActor object`

        A federated external workload authenticated via a verified OIDC token.

        Carries the verified issuer, subject, and audience claims from the
        presented JWT.

        - `type: optional "federated_identity_actor"`

          default: federated_identity_actor

        - `issuer: string`

        - `subject: string`

        - `audience: optional array of string`

        - `ip_address: optional string or null`

        - `user_agent: optional string or null`

      - `FederatedActor object`

        An external identity asserted by a trusted provider — a cloud-provider
        gateway or a customer-registered federation issuer — acting without an
        Anthropic-provisioned account or service account.

        - `type: optional "federated_actor"`

          default: federated_actor

        - `provider: Aws or Azure or Gcp or Oidc`

          - `Aws object`

            Asserting party: the AWS account the organization is bound to.

            - `type: optional "aws"`

              default: aws

            - `account_id: string`

            - `signed_principal: string`

              The AWS-signed ARN of the IAM principal that requested the token.

          - `Azure object`

            Asserting party: the Azure subscription the organization is bound to.

            - `type: optional "azure"`

              default: azure

            - `subscription_id: string`

          - `Gcp object`

            Asserting party: the GCP project the organization is bound to.

            - `type: optional "gcp"`

              default: gcp

            - `project_number: string`

          - `Oidc object`

            Asserting party: a customer-registered OIDC federation issuer.

            - `type: optional "oidc"`

              default: oidc

            - `issuer: optional string or null`

              The federation issuer's URL. Null when the presented credential failed verification.

        - `ip_address: optional string or null`

        - `subject: optional string or null`

          The provider's verified identifier for the caller; its form depends on the provider.

        - `user_agent: optional string or null`

      - `AttestedDeviceActor object`

        An attested mobile device authenticated via Apple App Attest.

        - `type: optional "attested_device_actor"`

          default: attested_device_actor

        - `external_client_id: string`

        - `kid_hash: string`

        - `ip_address: optional string or null`

        - `user_agent: optional string or null`

    - `user_id: string`

      Tagged ID of the removed member

    - `workspace_id: string`

      Tagged ID of the workspace

    - `id: optional string`

      Unique identifier for the activity e.g. 'activity_abcd1234'

    - `created_at: optional string`

      When this activity occurred.

      format: date-time

    - `organization_id: optional string or null`

      Organization ID this activity is associated with

    - `organization_uuid: optional string or null`

      Organization UUID where the activity occurred. Null when the activity is not tied to an organization (for example, login and logout events or calls to the Compliance API).

  - `PlatformWorkspaceMemberUpdated object`

    A workspace member was updated.

    - `type: optional "platform_workspace_member_updated"`

      default: platform_workspace_member_updated

    - `actor: APIActor or UserActor or UnauthenticatedUserActor or 9 more`

      - `APIActor object`

        - `type: optional "api_actor"`

          default: api_actor

        - `api_key_id: string`

        - `ip_address: string`

        - `user_agent: string`

      - `UserActor object`

        - `type: optional "user_actor"`

          default: user_actor

        - `email_address: string`

          format: email

        - `ip_address: string`

        - `user_agent: string`

        - `user_id: string`

      - `UnauthenticatedUserActor object`

        - `type: optional "unauthenticated_user_actor"`

          default: unauthenticated_user_actor

        - `ip_address: string`

        - `user_agent: string`

        - `unauthenticated_email_address: optional string or null`

          format: email

      - `AnthropicActor object`

        - `type: optional "anthropic_actor"`

          default: anthropic_actor

        - `email_address: optional string or null`

          format: email

      - `SystemActor object`

        Automated background processing performed by Anthropic systems, acting
        without a user or customer credential.

        - `type: optional "system_actor"`

          default: system_actor

        - `service: optional string or null`

          Name of the automated process that performed the action, when known.

      - `AgentActor object`

        An agent acting under its own identity rather than a user's.

        - `type: optional "agent_actor"`

          default: agent_actor

        - `agent_id: string`

          The agent's ID, such as "cagt_01HX...".

      - `AdminAPIKeyActor object`

        - `type: optional "admin_api_key_actor"`

          default: admin_api_key_actor

        - `admin_api_key_id: string`

        - `ip_address: string`

        - `user_agent: string`

      - `ServiceAccountActor object`

        - `type: optional "service_account_actor"`

          default: service_account_actor

        - `ip_address: string`

        - `service_account_id: string`

        - `user_agent: string`

      - `ScimDirectorySyncActor object`

        - `type: optional "scim_directory_sync_actor"`

          default: scim_directory_sync_actor

        - `directory_id: string`

        - `workos_event_id: string`

        - `idp_connection_type: optional string or null`

      - `FederatedIdentityActor object`

        A federated external workload authenticated via a verified OIDC token.

        Carries the verified issuer, subject, and audience claims from the
        presented JWT.

        - `type: optional "federated_identity_actor"`

          default: federated_identity_actor

        - `issuer: string`

        - `subject: string`

        - `audience: optional array of string`

        - `ip_address: optional string or null`

        - `user_agent: optional string or null`

      - `FederatedActor object`

        An external identity asserted by a trusted provider — a cloud-provider
        gateway or a customer-registered federation issuer — acting without an
        Anthropic-provisioned account or service account.

        - `type: optional "federated_actor"`

          default: federated_actor

        - `provider: Aws or Azure or Gcp or Oidc`

          - `Aws object`

            Asserting party: the AWS account the organization is bound to.

            - `type: optional "aws"`

              default: aws

            - `account_id: string`

            - `signed_principal: string`

              The AWS-signed ARN of the IAM principal that requested the token.

          - `Azure object`

            Asserting party: the Azure subscription the organization is bound to.

            - `type: optional "azure"`

              default: azure

            - `subscription_id: string`

          - `Gcp object`

            Asserting party: the GCP project the organization is bound to.

            - `type: optional "gcp"`

              default: gcp

            - `project_number: string`

          - `Oidc object`

            Asserting party: a customer-registered OIDC federation issuer.

            - `type: optional "oidc"`

              default: oidc

            - `issuer: optional string or null`

              The federation issuer's URL. Null when the presented credential failed verification.

        - `ip_address: optional string or null`

        - `subject: optional string or null`

          The provider's verified identifier for the caller; its form depends on the provider.

        - `user_agent: optional string or null`

      - `AttestedDeviceActor object`

        An attested mobile device authenticated via Apple App Attest.

        - `type: optional "attested_device_actor"`

          default: attested_device_actor

        - `external_client_id: string`

        - `kid_hash: string`

        - `ip_address: optional string or null`

        - `user_agent: optional string or null`

    - `user_id: string`

      Tagged ID of the updated member

    - `workspace_id: string`

      Tagged ID of the workspace

    - `id: optional string`

      Unique identifier for the activity e.g. 'activity_abcd1234'

    - `created_at: optional string`

      When this activity occurred.

      format: date-time

    - `organization_id: optional string or null`

      Organization ID this activity is associated with

    - `organization_uuid: optional string or null`

      Organization UUID where the activity occurred. Null when the activity is not tied to an organization (for example, login and logout events or calls to the Compliance API).

    - `updates: optional array of object`

      The field-level changes applied in this update

      - `type: "unspecified" or "workspace_role"`

        The workspace member field that changed

        - `"unspecified"`

        - `"workspace_role"`

      - `current_value: string`

        Field value immediately after this change

      - `previous_value: string`

        Field value immediately before this change

  - `PlatformWorkspaceMemberViewed object`

    A workspace member was viewed.

    - `type: optional "platform_workspace_member_viewed"`

      default: platform_workspace_member_viewed

    - `actor: APIActor or UserActor or UnauthenticatedUserActor or 9 more`

      - `APIActor object`

        - `type: optional "api_actor"`

          default: api_actor

        - `api_key_id: string`

        - `ip_address: string`

        - `user_agent: string`

      - `UserActor object`

        - `type: optional "user_actor"`

          default: user_actor

        - `email_address: string`

          format: email

        - `ip_address: string`

        - `user_agent: string`

        - `user_id: string`

      - `UnauthenticatedUserActor object`

        - `type: optional "unauthenticated_user_actor"`

          default: unauthenticated_user_actor

        - `ip_address: string`

        - `user_agent: string`

        - `unauthenticated_email_address: optional string or null`

          format: email

      - `AnthropicActor object`

        - `type: optional "anthropic_actor"`

          default: anthropic_actor

        - `email_address: optional string or null`

          format: email

      - `SystemActor object`

        Automated background processing performed by Anthropic systems, acting
        without a user or customer credential.

        - `type: optional "system_actor"`

          default: system_actor

        - `service: optional string or null`

          Name of the automated process that performed the action, when known.

      - `AgentActor object`

        An agent acting under its own identity rather than a user's.

        - `type: optional "agent_actor"`

          default: agent_actor

        - `agent_id: string`

          The agent's ID, such as "cagt_01HX...".

      - `AdminAPIKeyActor object`

        - `type: optional "admin_api_key_actor"`

          default: admin_api_key_actor

        - `admin_api_key_id: string`

        - `ip_address: string`

        - `user_agent: string`

      - `ServiceAccountActor object`

        - `type: optional "service_account_actor"`

          default: service_account_actor

        - `ip_address: string`

        - `service_account_id: string`

        - `user_agent: string`

      - `ScimDirectorySyncActor object`

        - `type: optional "scim_directory_sync_actor"`

          default: scim_directory_sync_actor

        - `directory_id: string`

        - `workos_event_id: string`

        - `idp_connection_type: optional string or null`

      - `FederatedIdentityActor object`

        A federated external workload authenticated via a verified OIDC token.

        Carries the verified issuer, subject, and audience claims from the
        presented JWT.

        - `type: optional "federated_identity_actor"`

          default: federated_identity_actor

        - `issuer: string`

        - `subject: string`

        - `audience: optional array of string`

        - `ip_address: optional string or null`

        - `user_agent: optional string or null`

      - `FederatedActor object`

        An external identity asserted by a trusted provider — a cloud-provider
        gateway or a customer-registered federation issuer — acting without an
        Anthropic-provisioned account or service account.

        - `type: optional "federated_actor"`

          default: federated_actor

        - `provider: Aws or Azure or Gcp or Oidc`

          - `Aws object`

            Asserting party: the AWS account the organization is bound to.

            - `type: optional "aws"`

              default: aws

            - `account_id: string`

            - `signed_principal: string`

              The AWS-signed ARN of the IAM principal that requested the token.

          - `Azure object`

            Asserting party: the Azure subscription the organization is bound to.

            - `type: optional "azure"`

              default: azure

            - `subscription_id: string`

          - `Gcp object`

            Asserting party: the GCP project the organization is bound to.

            - `type: optional "gcp"`

              default: gcp

            - `project_number: string`

          - `Oidc object`

            Asserting party: a customer-registered OIDC federation issuer.

            - `type: optional "oidc"`

              default: oidc

            - `issuer: optional string or null`

              The federation issuer's URL. Null when the presented credential failed verification.

        - `ip_address: optional string or null`

        - `subject: optional string or null`

          The provider's verified identifier for the caller; its form depends on the provider.

        - `user_agent: optional string or null`

      - `AttestedDeviceActor object`

        An attested mobile device authenticated via Apple App Attest.

        - `type: optional "attested_device_actor"`

          default: attested_device_actor

        - `external_client_id: string`

        - `kid_hash: string`

        - `ip_address: optional string or null`

        - `user_agent: optional string or null`

    - `user_id: string`

      Tagged ID of the viewed member

    - `workspace_id: string`

      Tagged ID of the workspace

    - `id: optional string`

      Unique identifier for the activity e.g. 'activity_abcd1234'

    - `created_at: optional string`

      When this activity occurred.

      format: date-time

    - `organization_id: optional string or null`

      Organization ID this activity is associated with

    - `organization_uuid: optional string or null`

      Organization UUID where the activity occurred. Null when the activity is not tied to an organization (for example, login and logout events or calls to the Compliance API).

  - `PlatformWorkspaceMembersListed object`

    Workspace members were listed.

    - `type: optional "platform_workspace_members_listed"`

      default: platform_workspace_members_listed

    - `actor: APIActor or UserActor or UnauthenticatedUserActor or 9 more`

      - `APIActor object`

        - `type: optional "api_actor"`

          default: api_actor

        - `api_key_id: string`

        - `ip_address: string`

        - `user_agent: string`

      - `UserActor object`

        - `type: optional "user_actor"`

          default: user_actor

        - `email_address: string`

          format: email

        - `ip_address: string`

        - `user_agent: string`

        - `user_id: string`

      - `UnauthenticatedUserActor object`

        - `type: optional "unauthenticated_user_actor"`

          default: unauthenticated_user_actor

        - `ip_address: string`

        - `user_agent: string`

        - `unauthenticated_email_address: optional string or null`

          format: email

      - `AnthropicActor object`

        - `type: optional "anthropic_actor"`

          default: anthropic_actor

        - `email_address: optional string or null`

          format: email

      - `SystemActor object`

        Automated background processing performed by Anthropic systems, acting
        without a user or customer credential.

        - `type: optional "system_actor"`

          default: system_actor

        - `service: optional string or null`

          Name of the automated process that performed the action, when known.

      - `AgentActor object`

        An agent acting under its own identity rather than a user's.

        - `type: optional "agent_actor"`

          default: agent_actor

        - `agent_id: string`

          The agent's ID, such as "cagt_01HX...".

      - `AdminAPIKeyActor object`

        - `type: optional "admin_api_key_actor"`

          default: admin_api_key_actor

        - `admin_api_key_id: string`

        - `ip_address: string`

        - `user_agent: string`

      - `ServiceAccountActor object`

        - `type: optional "service_account_actor"`

          default: service_account_actor

        - `ip_address: string`

        - `service_account_id: string`

        - `user_agent: string`

      - `ScimDirectorySyncActor object`

        - `type: optional "scim_directory_sync_actor"`

          default: scim_directory_sync_actor

        - `directory_id: string`

        - `workos_event_id: string`

        - `idp_connection_type: optional string or null`

      - `FederatedIdentityActor object`

        A federated external workload authenticated via a verified OIDC token.

        Carries the verified issuer, subject, and audience claims from the
        presented JWT.

        - `type: optional "federated_identity_actor"`

          default: federated_identity_actor

        - `issuer: string`

        - `subject: string`

        - `audience: optional array of string`

        - `ip_address: optional string or null`

        - `user_agent: optional string or null`

      - `FederatedActor object`

        An external identity asserted by a trusted provider — a cloud-provider
        gateway or a customer-registered federation issuer — acting without an
        Anthropic-provisioned account or service account.

        - `type: optional "federated_actor"`

          default: federated_actor

        - `provider: Aws or Azure or Gcp or Oidc`

          - `Aws object`

            Asserting party: the AWS account the organization is bound to.

            - `type: optional "aws"`

              default: aws

            - `account_id: string`

            - `signed_principal: string`

              The AWS-signed ARN of the IAM principal that requested the token.

          - `Azure object`

            Asserting party: the Azure subscription the organization is bound to.

            - `type: optional "azure"`

              default: azure

            - `subscription_id: string`

          - `Gcp object`

            Asserting party: the GCP project the organization is bound to.

            - `type: optional "gcp"`

              default: gcp

            - `project_number: string`

          - `Oidc object`

            Asserting party: a customer-registered OIDC federation issuer.

            - `type: optional "oidc"`

              default: oidc

            - `issuer: optional string or null`

              The federation issuer's URL. Null when the presented credential failed verification.

        - `ip_address: optional string or null`

        - `subject: optional string or null`

          The provider's verified identifier for the caller; its form depends on the provider.

        - `user_agent: optional string or null`

      - `AttestedDeviceActor object`

        An attested mobile device authenticated via Apple App Attest.

        - `type: optional "attested_device_actor"`

          default: attested_device_actor

        - `external_client_id: string`

        - `kid_hash: string`

        - `ip_address: optional string or null`

        - `user_agent: optional string or null`

    - `workspace_id: string`

      Tagged ID of the workspace

    - `id: optional string`

      Unique identifier for the activity e.g. 'activity_abcd1234'

    - `created_at: optional string`

      When this activity occurred.

      format: date-time

    - `organization_id: optional string or null`

      Organization ID this activity is associated with

    - `organization_uuid: optional string or null`

      Organization UUID where the activity occurred. Null when the activity is not tied to an organization (for example, login and logout events or calls to the Compliance API).

  - `PlatformWorkspaceRateLimitDeleted object`

    A workspace rate limit was deleted.

    - `type: optional "platform_workspace_rate_limit_deleted"`

      default: platform_workspace_rate_limit_deleted

    - `actor: APIActor or UserActor or UnauthenticatedUserActor or 9 more`

      - `APIActor object`

        - `type: optional "api_actor"`

          default: api_actor

        - `api_key_id: string`

        - `ip_address: string`

        - `user_agent: string`

      - `UserActor object`

        - `type: optional "user_actor"`

          default: user_actor

        - `email_address: string`

          format: email

        - `ip_address: string`

        - `user_agent: string`

        - `user_id: string`

      - `UnauthenticatedUserActor object`

        - `type: optional "unauthenticated_user_actor"`

          default: unauthenticated_user_actor

        - `ip_address: string`

        - `user_agent: string`

        - `unauthenticated_email_address: optional string or null`

          format: email

      - `AnthropicActor object`

        - `type: optional "anthropic_actor"`

          default: anthropic_actor

        - `email_address: optional string or null`

          format: email

      - `SystemActor object`

        Automated background processing performed by Anthropic systems, acting
        without a user or customer credential.

        - `type: optional "system_actor"`

          default: system_actor

        - `service: optional string or null`

          Name of the automated process that performed the action, when known.

      - `AgentActor object`

        An agent acting under its own identity rather than a user's.

        - `type: optional "agent_actor"`

          default: agent_actor

        - `agent_id: string`

          The agent's ID, such as "cagt_01HX...".

      - `AdminAPIKeyActor object`

        - `type: optional "admin_api_key_actor"`

          default: admin_api_key_actor

        - `admin_api_key_id: string`

        - `ip_address: string`

        - `user_agent: string`

      - `ServiceAccountActor object`

        - `type: optional "service_account_actor"`

          default: service_account_actor

        - `ip_address: string`

        - `service_account_id: string`

        - `user_agent: string`

      - `ScimDirectorySyncActor object`

        - `type: optional "scim_directory_sync_actor"`

          default: scim_directory_sync_actor

        - `directory_id: string`

        - `workos_event_id: string`

        - `idp_connection_type: optional string or null`

      - `FederatedIdentityActor object`

        A federated external workload authenticated via a verified OIDC token.

        Carries the verified issuer, subject, and audience claims from the
        presented JWT.

        - `type: optional "federated_identity_actor"`

          default: federated_identity_actor

        - `issuer: string`

        - `subject: string`

        - `audience: optional array of string`

        - `ip_address: optional string or null`

        - `user_agent: optional string or null`

      - `FederatedActor object`

        An external identity asserted by a trusted provider — a cloud-provider
        gateway or a customer-registered federation issuer — acting without an
        Anthropic-provisioned account or service account.

        - `type: optional "federated_actor"`

          default: federated_actor

        - `provider: Aws or Azure or Gcp or Oidc`

          - `Aws object`

            Asserting party: the AWS account the organization is bound to.

            - `type: optional "aws"`

              default: aws

            - `account_id: string`

            - `signed_principal: string`

              The AWS-signed ARN of the IAM principal that requested the token.

          - `Azure object`

            Asserting party: the Azure subscription the organization is bound to.

            - `type: optional "azure"`

              default: azure

            - `subscription_id: string`

          - `Gcp object`

            Asserting party: the GCP project the organization is bound to.

            - `type: optional "gcp"`

              default: gcp

            - `project_number: string`

          - `Oidc object`

            Asserting party: a customer-registered OIDC federation issuer.

            - `type: optional "oidc"`

              default: oidc

            - `issuer: optional string or null`

              The federation issuer's URL. Null when the presented credential failed verification.

        - `ip_address: optional string or null`

        - `subject: optional string or null`

          The provider's verified identifier for the caller; its form depends on the provider.

        - `user_agent: optional string or null`

      - `AttestedDeviceActor object`

        An attested mobile device authenticated via Apple App Attest.

        - `type: optional "attested_device_actor"`

          default: attested_device_actor

        - `external_client_id: string`

        - `kid_hash: string`

        - `ip_address: optional string or null`

        - `user_agent: optional string or null`

    - `limiter_type: string`

      Type of rate limiter

    - `model_group: string`

      Model group the rate limit applied to

    - `workspace_id: string`

      Tagged ID of the workspace

    - `id: optional string`

      Unique identifier for the activity e.g. 'activity_abcd1234'

    - `created_at: optional string`

      When this activity occurred.

      format: date-time

    - `organization_id: optional string or null`

      Organization ID this activity is associated with

    - `organization_uuid: optional string or null`

      Organization UUID where the activity occurred. Null when the activity is not tied to an organization (for example, login and logout events or calls to the Compliance API).

  - `PlatformWorkspaceRateLimitUpdated object`

    A workspace rate limit was created or updated.

    - `type: optional "platform_workspace_rate_limit_updated"`

      default: platform_workspace_rate_limit_updated

    - `actor: APIActor or UserActor or UnauthenticatedUserActor or 9 more`

      - `APIActor object`

        - `type: optional "api_actor"`

          default: api_actor

        - `api_key_id: string`

        - `ip_address: string`

        - `user_agent: string`

      - `UserActor object`

        - `type: optional "user_actor"`

          default: user_actor

        - `email_address: string`

          format: email

        - `ip_address: string`

        - `user_agent: string`

        - `user_id: string`

      - `UnauthenticatedUserActor object`

        - `type: optional "unauthenticated_user_actor"`

          default: unauthenticated_user_actor

        - `ip_address: string`

        - `user_agent: string`

        - `unauthenticated_email_address: optional string or null`

          format: email

      - `AnthropicActor object`

        - `type: optional "anthropic_actor"`

          default: anthropic_actor

        - `email_address: optional string or null`

          format: email

      - `SystemActor object`

        Automated background processing performed by Anthropic systems, acting
        without a user or customer credential.

        - `type: optional "system_actor"`

          default: system_actor

        - `service: optional string or null`

          Name of the automated process that performed the action, when known.

      - `AgentActor object`

        An agent acting under its own identity rather than a user's.

        - `type: optional "agent_actor"`

          default: agent_actor

        - `agent_id: string`

          The agent's ID, such as "cagt_01HX...".

      - `AdminAPIKeyActor object`

        - `type: optional "admin_api_key_actor"`

          default: admin_api_key_actor

        - `admin_api_key_id: string`

        - `ip_address: string`

        - `user_agent: string`

      - `ServiceAccountActor object`

        - `type: optional "service_account_actor"`

          default: service_account_actor

        - `ip_address: string`

        - `service_account_id: string`

        - `user_agent: string`

      - `ScimDirectorySyncActor object`

        - `type: optional "scim_directory_sync_actor"`

          default: scim_directory_sync_actor

        - `directory_id: string`

        - `workos_event_id: string`

        - `idp_connection_type: optional string or null`

      - `FederatedIdentityActor object`

        A federated external workload authenticated via a verified OIDC token.

        Carries the verified issuer, subject, and audience claims from the
        presented JWT.

        - `type: optional "federated_identity_actor"`

          default: federated_identity_actor

        - `issuer: string`

        - `subject: string`

        - `audience: optional array of string`

        - `ip_address: optional string or null`

        - `user_agent: optional string or null`

      - `FederatedActor object`

        An external identity asserted by a trusted provider — a cloud-provider
        gateway or a customer-registered federation issuer — acting without an
        Anthropic-provisioned account or service account.

        - `type: optional "federated_actor"`

          default: federated_actor

        - `provider: Aws or Azure or Gcp or Oidc`

          - `Aws object`

            Asserting party: the AWS account the organization is bound to.

            - `type: optional "aws"`

              default: aws

            - `account_id: string`

            - `signed_principal: string`

              The AWS-signed ARN of the IAM principal that requested the token.

          - `Azure object`

            Asserting party: the Azure subscription the organization is bound to.

            - `type: optional "azure"`

              default: azure

            - `subscription_id: string`

          - `Gcp object`

            Asserting party: the GCP project the organization is bound to.

            - `type: optional "gcp"`

              default: gcp

            - `project_number: string`

          - `Oidc object`

            Asserting party: a customer-registered OIDC federation issuer.

            - `type: optional "oidc"`

              default: oidc

            - `issuer: optional string or null`

              The federation issuer's URL. Null when the presented credential failed verification.

        - `ip_address: optional string or null`

        - `subject: optional string or null`

          The provider's verified identifier for the caller; its form depends on the provider.

        - `user_agent: optional string or null`

      - `AttestedDeviceActor object`

        An attested mobile device authenticated via Apple App Attest.

        - `type: optional "attested_device_actor"`

          default: attested_device_actor

        - `external_client_id: string`

        - `kid_hash: string`

        - `ip_address: optional string or null`

        - `user_agent: optional string or null`

    - `limiter_type: string`

      Type of rate limiter

    - `model_group: string`

      Model group the rate limit applies to

    - `value: number`

      New rate limit value

    - `workspace_id: string`

      Tagged ID of the workspace

    - `id: optional string`

      Unique identifier for the activity e.g. 'activity_abcd1234'

    - `created_at: optional string`

      When this activity occurred.

      format: date-time

    - `organization_id: optional string or null`

      Organization ID this activity is associated with

    - `organization_uuid: optional string or null`

      Organization UUID where the activity occurred. Null when the activity is not tied to an organization (for example, login and logout events or calls to the Compliance API).

  - `PlatformWorkspaceUpdated object`

    A workspace was updated.

    - `type: optional "platform_workspace_updated"`

      default: platform_workspace_updated

    - `actor: APIActor or UserActor or UnauthenticatedUserActor or 9 more`

      - `APIActor object`

        - `type: optional "api_actor"`

          default: api_actor

        - `api_key_id: string`

        - `ip_address: string`

        - `user_agent: string`

      - `UserActor object`

        - `type: optional "user_actor"`

          default: user_actor

        - `email_address: string`

          format: email

        - `ip_address: string`

        - `user_agent: string`

        - `user_id: string`

      - `UnauthenticatedUserActor object`

        - `type: optional "unauthenticated_user_actor"`

          default: unauthenticated_user_actor

        - `ip_address: string`

        - `user_agent: string`

        - `unauthenticated_email_address: optional string or null`

          format: email

      - `AnthropicActor object`

        - `type: optional "anthropic_actor"`

          default: anthropic_actor

        - `email_address: optional string or null`

          format: email

      - `SystemActor object`

        Automated background processing performed by Anthropic systems, acting
        without a user or customer credential.

        - `type: optional "system_actor"`

          default: system_actor

        - `service: optional string or null`

          Name of the automated process that performed the action, when known.

      - `AgentActor object`

        An agent acting under its own identity rather than a user's.

        - `type: optional "agent_actor"`

          default: agent_actor

        - `agent_id: string`

          The agent's ID, such as "cagt_01HX...".

      - `AdminAPIKeyActor object`

        - `type: optional "admin_api_key_actor"`

          default: admin_api_key_actor

        - `admin_api_key_id: string`

        - `ip_address: string`

        - `user_agent: string`

      - `ServiceAccountActor object`

        - `type: optional "service_account_actor"`

          default: service_account_actor

        - `ip_address: string`

        - `service_account_id: string`

        - `user_agent: string`

      - `ScimDirectorySyncActor object`

        - `type: optional "scim_directory_sync_actor"`

          default: scim_directory_sync_actor

        - `directory_id: string`

        - `workos_event_id: string`

        - `idp_connection_type: optional string or null`

      - `FederatedIdentityActor object`

        A federated external workload authenticated via a verified OIDC token.

        Carries the verified issuer, subject, and audience claims from the
        presented JWT.

        - `type: optional "federated_identity_actor"`

          default: federated_identity_actor

        - `issuer: string`

        - `subject: string`

        - `audience: optional array of string`

        - `ip_address: optional string or null`

        - `user_agent: optional string or null`

      - `FederatedActor object`

        An external identity asserted by a trusted provider — a cloud-provider
        gateway or a customer-registered federation issuer — acting without an
        Anthropic-provisioned account or service account.

        - `type: optional "federated_actor"`

          default: federated_actor

        - `provider: Aws or Azure or Gcp or Oidc`

          - `Aws object`

            Asserting party: the AWS account the organization is bound to.

            - `type: optional "aws"`

              default: aws

            - `account_id: string`

            - `signed_principal: string`

              The AWS-signed ARN of the IAM principal that requested the token.

          - `Azure object`

            Asserting party: the Azure subscription the organization is bound to.

            - `type: optional "azure"`

              default: azure

            - `subscription_id: string`

          - `Gcp object`

            Asserting party: the GCP project the organization is bound to.

            - `type: optional "gcp"`

              default: gcp

            - `project_number: string`

          - `Oidc object`

            Asserting party: a customer-registered OIDC federation issuer.

            - `type: optional "oidc"`

              default: oidc

            - `issuer: optional string or null`

              The federation issuer's URL. Null when the presented credential failed verification.

        - `ip_address: optional string or null`

        - `subject: optional string or null`

          The provider's verified identifier for the caller; its form depends on the provider.

        - `user_agent: optional string or null`

      - `AttestedDeviceActor object`

        An attested mobile device authenticated via Apple App Attest.

        - `type: optional "attested_device_actor"`

          default: attested_device_actor

        - `external_client_id: string`

        - `kid_hash: string`

        - `ip_address: optional string or null`

        - `user_agent: optional string or null`

    - `workspace_id: string`

      Tagged ID of the updated workspace

    - `id: optional string`

      Unique identifier for the activity e.g. 'activity_abcd1234'

    - `created_at: optional string`

      When this activity occurred.

      format: date-time

    - `organization_id: optional string or null`

      Organization ID this activity is associated with

    - `organization_uuid: optional string or null`

      Organization UUID where the activity occurred. Null when the activity is not tied to an organization (for example, login and logout events or calls to the Compliance API).

    - `updates: optional array of object`

      The field-level changes applied in this update

      - `type: "allowed_inference_geos" or "default_inference_geo" or "display_color" or 9 more`

        The workspace field that changed. The types that start with `max_` are limits, and an empty value means that the workspace has no such limit.

        - `"allowed_inference_geos"`

        - `"default_inference_geo"`

        - `"display_color"`

        - `"external_key_config_id"`

        - `"inference_data_retention"`

        - `"max_api_key_age_hours"`

        - `"max_api_keys"`

        - `"max_members"`

        - `"max_oauth_apps"`

        - `"name"`

        - `"tag_count"`

        - `"unspecified"`

      - `current_value: string`

        Field value immediately after this change. For tag_count, the number of tags as a decimal string; tag keys and values are never recorded.

      - `previous_value: string`

        Field value immediately before this change. For tag_count, the number of tags as a decimal string; tag keys and values are never recorded.

  - `PlatformWorkspaceUserProfileAttached object`

    A user profile was attached to a workspace, so that inference requests served by the workspace must name that profile.

    - `type: optional "platform_workspace_user_profile_attached"`

      default: platform_workspace_user_profile_attached

    - `actor: APIActor or UserActor or UnauthenticatedUserActor or 9 more`

      - `APIActor object`

        - `type: optional "api_actor"`

          default: api_actor

        - `api_key_id: string`

        - `ip_address: string`

        - `user_agent: string`

      - `UserActor object`

        - `type: optional "user_actor"`

          default: user_actor

        - `email_address: string`

          format: email

        - `ip_address: string`

        - `user_agent: string`

        - `user_id: string`

      - `UnauthenticatedUserActor object`

        - `type: optional "unauthenticated_user_actor"`

          default: unauthenticated_user_actor

        - `ip_address: string`

        - `user_agent: string`

        - `unauthenticated_email_address: optional string or null`

          format: email

      - `AnthropicActor object`

        - `type: optional "anthropic_actor"`

          default: anthropic_actor

        - `email_address: optional string or null`

          format: email

      - `SystemActor object`

        Automated background processing performed by Anthropic systems, acting
        without a user or customer credential.

        - `type: optional "system_actor"`

          default: system_actor

        - `service: optional string or null`

          Name of the automated process that performed the action, when known.

      - `AgentActor object`

        An agent acting under its own identity rather than a user's.

        - `type: optional "agent_actor"`

          default: agent_actor

        - `agent_id: string`

          The agent's ID, such as "cagt_01HX...".

      - `AdminAPIKeyActor object`

        - `type: optional "admin_api_key_actor"`

          default: admin_api_key_actor

        - `admin_api_key_id: string`

        - `ip_address: string`

        - `user_agent: string`

      - `ServiceAccountActor object`

        - `type: optional "service_account_actor"`

          default: service_account_actor

        - `ip_address: string`

        - `service_account_id: string`

        - `user_agent: string`

      - `ScimDirectorySyncActor object`

        - `type: optional "scim_directory_sync_actor"`

          default: scim_directory_sync_actor

        - `directory_id: string`

        - `workos_event_id: string`

        - `idp_connection_type: optional string or null`

      - `FederatedIdentityActor object`

        A federated external workload authenticated via a verified OIDC token.

        Carries the verified issuer, subject, and audience claims from the
        presented JWT.

        - `type: optional "federated_identity_actor"`

          default: federated_identity_actor

        - `issuer: string`

        - `subject: string`

        - `audience: optional array of string`

        - `ip_address: optional string or null`

        - `user_agent: optional string or null`

      - `FederatedActor object`

        An external identity asserted by a trusted provider — a cloud-provider
        gateway or a customer-registered federation issuer — acting without an
        Anthropic-provisioned account or service account.

        - `type: optional "federated_actor"`

          default: federated_actor

        - `provider: Aws or Azure or Gcp or Oidc`

          - `Aws object`

            Asserting party: the AWS account the organization is bound to.

            - `type: optional "aws"`

              default: aws

            - `account_id: string`

            - `signed_principal: string`

              The AWS-signed ARN of the IAM principal that requested the token.

          - `Azure object`

            Asserting party: the Azure subscription the organization is bound to.

            - `type: optional "azure"`

              default: azure

            - `subscription_id: string`

          - `Gcp object`

            Asserting party: the GCP project the organization is bound to.

            - `type: optional "gcp"`

              default: gcp

            - `project_number: string`

          - `Oidc object`

            Asserting party: a customer-registered OIDC federation issuer.

            - `type: optional "oidc"`

              default: oidc

            - `issuer: optional string or null`

              The federation issuer's URL. Null when the presented credential failed verification.

        - `ip_address: optional string or null`

        - `subject: optional string or null`

          The provider's verified identifier for the caller; its form depends on the provider.

        - `user_agent: optional string or null`

      - `AttestedDeviceActor object`

        An attested mobile device authenticated via Apple App Attest.

        - `type: optional "attested_device_actor"`

          default: attested_device_actor

        - `external_client_id: string`

        - `kid_hash: string`

        - `ip_address: optional string or null`

        - `user_agent: optional string or null`

    - `user_profile_id: string`

      Tagged ID of the attached user profile

    - `workspace_id: string`

      Tagged ID of the workspace

    - `id: optional string`

      Unique identifier for the activity e.g. 'activity_abcd1234'

    - `created_at: optional string`

      When this activity occurred.

      format: date-time

    - `organization_id: optional string or null`

      Organization ID this activity is associated with

    - `organization_uuid: optional string or null`

      Organization UUID where the activity occurred. Null when the activity is not tied to an organization (for example, login and logout events or calls to the Compliance API).

  - `ClaudePluginCreated object`

    Plugin was created.

    - `type: optional "claude_plugin_created"`

      default: claude_plugin_created

    - `actor: APIActor or UserActor or UnauthenticatedUserActor or 9 more`

      - `APIActor object`

        - `type: optional "api_actor"`

          default: api_actor

        - `api_key_id: string`

        - `ip_address: string`

        - `user_agent: string`

      - `UserActor object`

        - `type: optional "user_actor"`

          default: user_actor

        - `email_address: string`

          format: email

        - `ip_address: string`

        - `user_agent: string`

        - `user_id: string`

      - `UnauthenticatedUserActor object`

        - `type: optional "unauthenticated_user_actor"`

          default: unauthenticated_user_actor

        - `ip_address: string`

        - `user_agent: string`

        - `unauthenticated_email_address: optional string or null`

          format: email

      - `AnthropicActor object`

        - `type: optional "anthropic_actor"`

          default: anthropic_actor

        - `email_address: optional string or null`

          format: email

      - `SystemActor object`

        Automated background processing performed by Anthropic systems, acting
        without a user or customer credential.

        - `type: optional "system_actor"`

          default: system_actor

        - `service: optional string or null`

          Name of the automated process that performed the action, when known.

      - `AgentActor object`

        An agent acting under its own identity rather than a user's.

        - `type: optional "agent_actor"`

          default: agent_actor

        - `agent_id: string`

          The agent's ID, such as "cagt_01HX...".

      - `AdminAPIKeyActor object`

        - `type: optional "admin_api_key_actor"`

          default: admin_api_key_actor

        - `admin_api_key_id: string`

        - `ip_address: string`

        - `user_agent: string`

      - `ServiceAccountActor object`

        - `type: optional "service_account_actor"`

          default: service_account_actor

        - `ip_address: string`

        - `service_account_id: string`

        - `user_agent: string`

      - `ScimDirectorySyncActor object`

        - `type: optional "scim_directory_sync_actor"`

          default: scim_directory_sync_actor

        - `directory_id: string`

        - `workos_event_id: string`

        - `idp_connection_type: optional string or null`

      - `FederatedIdentityActor object`

        A federated external workload authenticated via a verified OIDC token.

        Carries the verified issuer, subject, and audience claims from the
        presented JWT.

        - `type: optional "federated_identity_actor"`

          default: federated_identity_actor

        - `issuer: string`

        - `subject: string`

        - `audience: optional array of string`

        - `ip_address: optional string or null`

        - `user_agent: optional string or null`

      - `FederatedActor object`

        An external identity asserted by a trusted provider — a cloud-provider
        gateway or a customer-registered federation issuer — acting without an
        Anthropic-provisioned account or service account.

        - `type: optional "federated_actor"`

          default: federated_actor

        - `provider: Aws or Azure or Gcp or Oidc`

          - `Aws object`

            Asserting party: the AWS account the organization is bound to.

            - `type: optional "aws"`

              default: aws

            - `account_id: string`

            - `signed_principal: string`

              The AWS-signed ARN of the IAM principal that requested the token.

          - `Azure object`

            Asserting party: the Azure subscription the organization is bound to.

            - `type: optional "azure"`

              default: azure

            - `subscription_id: string`

          - `Gcp object`

            Asserting party: the GCP project the organization is bound to.

            - `type: optional "gcp"`

              default: gcp

            - `project_number: string`

          - `Oidc object`

            Asserting party: a customer-registered OIDC federation issuer.

            - `type: optional "oidc"`

              default: oidc

            - `issuer: optional string or null`

              The federation issuer's URL. Null when the presented credential failed verification.

        - `ip_address: optional string or null`

        - `subject: optional string or null`

          The provider's verified identifier for the caller; its form depends on the provider.

        - `user_agent: optional string or null`

      - `AttestedDeviceActor object`

        An attested mobile device authenticated via Apple App Attest.

        - `type: optional "attested_device_actor"`

          default: attested_device_actor

        - `external_client_id: string`

        - `kid_hash: string`

        - `ip_address: optional string or null`

        - `user_agent: optional string or null`

    - `id: optional string`

      Unique identifier for the activity e.g. 'activity_abcd1234'

    - `created_at: optional string`

      When this activity occurred.

      format: date-time

    - `organization_id: optional string or null`

      Organization ID this activity is associated with

    - `organization_uuid: optional string or null`

      Organization UUID where the activity occurred. Null when the activity is not tied to an organization (for example, login and logout events or calls to the Compliance API).

    - `plugin_id: optional string or null`

    - `plugin_name: optional string or null`

  - `ClaudePluginDeleted object`

    Plugin was deleted.

    - `type: optional "claude_plugin_deleted"`

      default: claude_plugin_deleted

    - `actor: APIActor or UserActor or UnauthenticatedUserActor or 9 more`

      - `APIActor object`

        - `type: optional "api_actor"`

          default: api_actor

        - `api_key_id: string`

        - `ip_address: string`

        - `user_agent: string`

      - `UserActor object`

        - `type: optional "user_actor"`

          default: user_actor

        - `email_address: string`

          format: email

        - `ip_address: string`

        - `user_agent: string`

        - `user_id: string`

      - `UnauthenticatedUserActor object`

        - `type: optional "unauthenticated_user_actor"`

          default: unauthenticated_user_actor

        - `ip_address: string`

        - `user_agent: string`

        - `unauthenticated_email_address: optional string or null`

          format: email

      - `AnthropicActor object`

        - `type: optional "anthropic_actor"`

          default: anthropic_actor

        - `email_address: optional string or null`

          format: email

      - `SystemActor object`

        Automated background processing performed by Anthropic systems, acting
        without a user or customer credential.

        - `type: optional "system_actor"`

          default: system_actor

        - `service: optional string or null`

          Name of the automated process that performed the action, when known.

      - `AgentActor object`

        An agent acting under its own identity rather than a user's.

        - `type: optional "agent_actor"`

          default: agent_actor

        - `agent_id: string`

          The agent's ID, such as "cagt_01HX...".

      - `AdminAPIKeyActor object`

        - `type: optional "admin_api_key_actor"`

          default: admin_api_key_actor

        - `admin_api_key_id: string`

        - `ip_address: string`

        - `user_agent: string`

      - `ServiceAccountActor object`

        - `type: optional "service_account_actor"`

          default: service_account_actor

        - `ip_address: string`

        - `service_account_id: string`

        - `user_agent: string`

      - `ScimDirectorySyncActor object`

        - `type: optional "scim_directory_sync_actor"`

          default: scim_directory_sync_actor

        - `directory_id: string`

        - `workos_event_id: string`

        - `idp_connection_type: optional string or null`

      - `FederatedIdentityActor object`

        A federated external workload authenticated via a verified OIDC token.

        Carries the verified issuer, subject, and audience claims from the
        presented JWT.

        - `type: optional "federated_identity_actor"`

          default: federated_identity_actor

        - `issuer: string`

        - `subject: string`

        - `audience: optional array of string`

        - `ip_address: optional string or null`

        - `user_agent: optional string or null`

      - `FederatedActor object`

        An external identity asserted by a trusted provider — a cloud-provider
        gateway or a customer-registered federation issuer — acting without an
        Anthropic-provisioned account or service account.

        - `type: optional "federated_actor"`

          default: federated_actor

        - `provider: Aws or Azure or Gcp or Oidc`

          - `Aws object`

            Asserting party: the AWS account the organization is bound to.

            - `type: optional "aws"`

              default: aws

            - `account_id: string`

            - `signed_principal: string`

              The AWS-signed ARN of the IAM principal that requested the token.

          - `Azure object`

            Asserting party: the Azure subscription the organization is bound to.

            - `type: optional "azure"`

              default: azure

            - `subscription_id: string`

          - `Gcp object`

            Asserting party: the GCP project the organization is bound to.

            - `type: optional "gcp"`

              default: gcp

            - `project_number: string`

          - `Oidc object`

            Asserting party: a customer-registered OIDC federation issuer.

            - `type: optional "oidc"`

              default: oidc

            - `issuer: optional string or null`

              The federation issuer's URL. Null when the presented credential failed verification.

        - `ip_address: optional string or null`

        - `subject: optional string or null`

          The provider's verified identifier for the caller; its form depends on the provider.

        - `user_agent: optional string or null`

      - `AttestedDeviceActor object`

        An attested mobile device authenticated via Apple App Attest.

        - `type: optional "attested_device_actor"`

          default: attested_device_actor

        - `external_client_id: string`

        - `kid_hash: string`

        - `ip_address: optional string or null`

        - `user_agent: optional string or null`

    - `id: optional string`

      Unique identifier for the activity e.g. 'activity_abcd1234'

    - `created_at: optional string`

      When this activity occurred.

      format: date-time

    - `organization_id: optional string or null`

      Organization ID this activity is associated with

    - `organization_uuid: optional string or null`

      Organization UUID where the activity occurred. Null when the activity is not tied to an organization (for example, login and logout events or calls to the Compliance API).

    - `plugin_id: optional string or null`

    - `plugin_name: optional string or null`

  - `ClaudePluginDisabled object`

    User disabled a plugin for their account.

    - `type: optional "claude_plugin_disabled"`

      default: claude_plugin_disabled

    - `actor: APIActor or UserActor or UnauthenticatedUserActor or 9 more`

      - `APIActor object`

        - `type: optional "api_actor"`

          default: api_actor

        - `api_key_id: string`

        - `ip_address: string`

        - `user_agent: string`

      - `UserActor object`

        - `type: optional "user_actor"`

          default: user_actor

        - `email_address: string`

          format: email

        - `ip_address: string`

        - `user_agent: string`

        - `user_id: string`

      - `UnauthenticatedUserActor object`

        - `type: optional "unauthenticated_user_actor"`

          default: unauthenticated_user_actor

        - `ip_address: string`

        - `user_agent: string`

        - `unauthenticated_email_address: optional string or null`

          format: email

      - `AnthropicActor object`

        - `type: optional "anthropic_actor"`

          default: anthropic_actor

        - `email_address: optional string or null`

          format: email

      - `SystemActor object`

        Automated background processing performed by Anthropic systems, acting
        without a user or customer credential.

        - `type: optional "system_actor"`

          default: system_actor

        - `service: optional string or null`

          Name of the automated process that performed the action, when known.

      - `AgentActor object`

        An agent acting under its own identity rather than a user's.

        - `type: optional "agent_actor"`

          default: agent_actor

        - `agent_id: string`

          The agent's ID, such as "cagt_01HX...".

      - `AdminAPIKeyActor object`

        - `type: optional "admin_api_key_actor"`

          default: admin_api_key_actor

        - `admin_api_key_id: string`

        - `ip_address: string`

        - `user_agent: string`

      - `ServiceAccountActor object`

        - `type: optional "service_account_actor"`

          default: service_account_actor

        - `ip_address: string`

        - `service_account_id: string`

        - `user_agent: string`

      - `ScimDirectorySyncActor object`

        - `type: optional "scim_directory_sync_actor"`

          default: scim_directory_sync_actor

        - `directory_id: string`

        - `workos_event_id: string`

        - `idp_connection_type: optional string or null`

      - `FederatedIdentityActor object`

        A federated external workload authenticated via a verified OIDC token.

        Carries the verified issuer, subject, and audience claims from the
        presented JWT.

        - `type: optional "federated_identity_actor"`

          default: federated_identity_actor

        - `issuer: string`

        - `subject: string`

        - `audience: optional array of string`

        - `ip_address: optional string or null`

        - `user_agent: optional string or null`

      - `FederatedActor object`

        An external identity asserted by a trusted provider — a cloud-provider
        gateway or a customer-registered federation issuer — acting without an
        Anthropic-provisioned account or service account.

        - `type: optional "federated_actor"`

          default: federated_actor

        - `provider: Aws or Azure or Gcp or Oidc`

          - `Aws object`

            Asserting party: the AWS account the organization is bound to.

            - `type: optional "aws"`

              default: aws

            - `account_id: string`

            - `signed_principal: string`

              The AWS-signed ARN of the IAM principal that requested the token.

          - `Azure object`

            Asserting party: the Azure subscription the organization is bound to.

            - `type: optional "azure"`

              default: azure

            - `subscription_id: string`

          - `Gcp object`

            Asserting party: the GCP project the organization is bound to.

            - `type: optional "gcp"`

              default: gcp

            - `project_number: string`

          - `Oidc object`

            Asserting party: a customer-registered OIDC federation issuer.

            - `type: optional "oidc"`

              default: oidc

            - `issuer: optional string or null`

              The federation issuer's URL. Null when the presented credential failed verification.

        - `ip_address: optional string or null`

        - `subject: optional string or null`

          The provider's verified identifier for the caller; its form depends on the provider.

        - `user_agent: optional string or null`

      - `AttestedDeviceActor object`

        An attested mobile device authenticated via Apple App Attest.

        - `type: optional "attested_device_actor"`

          default: attested_device_actor

        - `external_client_id: string`

        - `kid_hash: string`

        - `ip_address: optional string or null`

        - `user_agent: optional string or null`

    - `id: optional string`

      Unique identifier for the activity e.g. 'activity_abcd1234'

    - `created_at: optional string`

      When this activity occurred.

      format: date-time

    - `marketplace_id: optional string or null`

      Identifier of the marketplace the plugin was installed from.

    - `organization_id: optional string or null`

      Organization ID this activity is associated with

    - `organization_uuid: optional string or null`

      Organization UUID where the activity occurred. Null when the activity is not tied to an organization (for example, login and logout events or calls to the Compliance API).

    - `plugin_id: optional string or null`

      Identifier of the plugin that was disabled.

    - `plugin_name: optional string or null`

      Name of the plugin that was disabled.

  - `ClaudePluginEnabled object`

    User enabled a plugin for their account.

    - `type: optional "claude_plugin_enabled"`

      default: claude_plugin_enabled

    - `actor: APIActor or UserActor or UnauthenticatedUserActor or 9 more`

      - `APIActor object`

        - `type: optional "api_actor"`

          default: api_actor

        - `api_key_id: string`

        - `ip_address: string`

        - `user_agent: string`

      - `UserActor object`

        - `type: optional "user_actor"`

          default: user_actor

        - `email_address: string`

          format: email

        - `ip_address: string`

        - `user_agent: string`

        - `user_id: string`

      - `UnauthenticatedUserActor object`

        - `type: optional "unauthenticated_user_actor"`

          default: unauthenticated_user_actor

        - `ip_address: string`

        - `user_agent: string`

        - `unauthenticated_email_address: optional string or null`

          format: email

      - `AnthropicActor object`

        - `type: optional "anthropic_actor"`

          default: anthropic_actor

        - `email_address: optional string or null`

          format: email

      - `SystemActor object`

        Automated background processing performed by Anthropic systems, acting
        without a user or customer credential.

        - `type: optional "system_actor"`

          default: system_actor

        - `service: optional string or null`

          Name of the automated process that performed the action, when known.

      - `AgentActor object`

        An agent acting under its own identity rather than a user's.

        - `type: optional "agent_actor"`

          default: agent_actor

        - `agent_id: string`

          The agent's ID, such as "cagt_01HX...".

      - `AdminAPIKeyActor object`

        - `type: optional "admin_api_key_actor"`

          default: admin_api_key_actor

        - `admin_api_key_id: string`

        - `ip_address: string`

        - `user_agent: string`

      - `ServiceAccountActor object`

        - `type: optional "service_account_actor"`

          default: service_account_actor

        - `ip_address: string`

        - `service_account_id: string`

        - `user_agent: string`

      - `ScimDirectorySyncActor object`

        - `type: optional "scim_directory_sync_actor"`

          default: scim_directory_sync_actor

        - `directory_id: string`

        - `workos_event_id: string`

        - `idp_connection_type: optional string or null`

      - `FederatedIdentityActor object`

        A federated external workload authenticated via a verified OIDC token.

        Carries the verified issuer, subject, and audience claims from the
        presented JWT.

        - `type: optional "federated_identity_actor"`

          default: federated_identity_actor

        - `issuer: string`

        - `subject: string`

        - `audience: optional array of string`

        - `ip_address: optional string or null`

        - `user_agent: optional string or null`

      - `FederatedActor object`

        An external identity asserted by a trusted provider — a cloud-provider
        gateway or a customer-registered federation issuer — acting without an
        Anthropic-provisioned account or service account.

        - `type: optional "federated_actor"`

          default: federated_actor

        - `provider: Aws or Azure or Gcp or Oidc`

          - `Aws object`

            Asserting party: the AWS account the organization is bound to.

            - `type: optional "aws"`

              default: aws

            - `account_id: string`

            - `signed_principal: string`

              The AWS-signed ARN of the IAM principal that requested the token.

          - `Azure object`

            Asserting party: the Azure subscription the organization is bound to.

            - `type: optional "azure"`

              default: azure

            - `subscription_id: string`

          - `Gcp object`

            Asserting party: the GCP project the organization is bound to.

            - `type: optional "gcp"`

              default: gcp

            - `project_number: string`

          - `Oidc object`

            Asserting party: a customer-registered OIDC federation issuer.

            - `type: optional "oidc"`

              default: oidc

            - `issuer: optional string or null`

              The federation issuer's URL. Null when the presented credential failed verification.

        - `ip_address: optional string or null`

        - `subject: optional string or null`

          The provider's verified identifier for the caller; its form depends on the provider.

        - `user_agent: optional string or null`

      - `AttestedDeviceActor object`

        An attested mobile device authenticated via Apple App Attest.

        - `type: optional "attested_device_actor"`

          default: attested_device_actor

        - `external_client_id: string`

        - `kid_hash: string`

        - `ip_address: optional string or null`

        - `user_agent: optional string or null`

    - `id: optional string`

      Unique identifier for the activity e.g. 'activity_abcd1234'

    - `created_at: optional string`

      When this activity occurred.

      format: date-time

    - `marketplace_id: optional string or null`

      Identifier of the marketplace the plugin was installed from.

    - `organization_id: optional string or null`

      Organization ID this activity is associated with

    - `organization_uuid: optional string or null`

      Organization UUID where the activity occurred. Null when the activity is not tied to an organization (for example, login and logout events or calls to the Compliance API).

    - `plugin_id: optional string or null`

      Identifier of the plugin that was enabled.

    - `plugin_name: optional string or null`

      Name of the plugin that was enabled.

  - `PluginInstallationPreferenceUpdated object`

    An org admin changed the installation preference for a plugin.

    - `type: optional "plugin_installation_preference_updated"`

      default: plugin_installation_preference_updated

    - `actor: APIActor or UserActor or UnauthenticatedUserActor or 9 more`

      - `APIActor object`

        - `type: optional "api_actor"`

          default: api_actor

        - `api_key_id: string`

        - `ip_address: string`

        - `user_agent: string`

      - `UserActor object`

        - `type: optional "user_actor"`

          default: user_actor

        - `email_address: string`

          format: email

        - `ip_address: string`

        - `user_agent: string`

        - `user_id: string`

      - `UnauthenticatedUserActor object`

        - `type: optional "unauthenticated_user_actor"`

          default: unauthenticated_user_actor

        - `ip_address: string`

        - `user_agent: string`

        - `unauthenticated_email_address: optional string or null`

          format: email

      - `AnthropicActor object`

        - `type: optional "anthropic_actor"`

          default: anthropic_actor

        - `email_address: optional string or null`

          format: email

      - `SystemActor object`

        Automated background processing performed by Anthropic systems, acting
        without a user or customer credential.

        - `type: optional "system_actor"`

          default: system_actor

        - `service: optional string or null`

          Name of the automated process that performed the action, when known.

      - `AgentActor object`

        An agent acting under its own identity rather than a user's.

        - `type: optional "agent_actor"`

          default: agent_actor

        - `agent_id: string`

          The agent's ID, such as "cagt_01HX...".

      - `AdminAPIKeyActor object`

        - `type: optional "admin_api_key_actor"`

          default: admin_api_key_actor

        - `admin_api_key_id: string`

        - `ip_address: string`

        - `user_agent: string`

      - `ServiceAccountActor object`

        - `type: optional "service_account_actor"`

          default: service_account_actor

        - `ip_address: string`

        - `service_account_id: string`

        - `user_agent: string`

      - `ScimDirectorySyncActor object`

        - `type: optional "scim_directory_sync_actor"`

          default: scim_directory_sync_actor

        - `directory_id: string`

        - `workos_event_id: string`

        - `idp_connection_type: optional string or null`

      - `FederatedIdentityActor object`

        A federated external workload authenticated via a verified OIDC token.

        Carries the verified issuer, subject, and audience claims from the
        presented JWT.

        - `type: optional "federated_identity_actor"`

          default: federated_identity_actor

        - `issuer: string`

        - `subject: string`

        - `audience: optional array of string`

        - `ip_address: optional string or null`

        - `user_agent: optional string or null`

      - `FederatedActor object`

        An external identity asserted by a trusted provider — a cloud-provider
        gateway or a customer-registered federation issuer — acting without an
        Anthropic-provisioned account or service account.

        - `type: optional "federated_actor"`

          default: federated_actor

        - `provider: Aws or Azure or Gcp or Oidc`

          - `Aws object`

            Asserting party: the AWS account the organization is bound to.

            - `type: optional "aws"`

              default: aws

            - `account_id: string`

            - `signed_principal: string`

              The AWS-signed ARN of the IAM principal that requested the token.

          - `Azure object`

            Asserting party: the Azure subscription the organization is bound to.

            - `type: optional "azure"`

              default: azure

            - `subscription_id: string`

          - `Gcp object`

            Asserting party: the GCP project the organization is bound to.

            - `type: optional "gcp"`

              default: gcp

            - `project_number: string`

          - `Oidc object`

            Asserting party: a customer-registered OIDC federation issuer.

            - `type: optional "oidc"`

              default: oidc

            - `issuer: optional string or null`

              The federation issuer's URL. Null when the presented credential failed verification.

        - `ip_address: optional string or null`

        - `subject: optional string or null`

          The provider's verified identifier for the caller; its form depends on the provider.

        - `user_agent: optional string or null`

      - `AttestedDeviceActor object`

        An attested mobile device authenticated via Apple App Attest.

        - `type: optional "attested_device_actor"`

          default: attested_device_actor

        - `external_client_id: string`

        - `kid_hash: string`

        - `ip_address: optional string or null`

        - `user_agent: optional string or null`

    - `marketplace_id: string`

      Marketplace ID

    - `plugin_name: string`

      Plugin name

    - `id: optional string`

      Unique identifier for the activity e.g. 'activity_abcd1234'

    - `action: optional string or null`

      Action taken (e.g. 'deleted' for clearing an override)

    - `attestations: optional array of object`

      Legal attestations given with this change, such as "safe_for_phi"; empty when the request carried none.

      - `type: string`

        Attestation type, such as "safe_for_phi" (acceptance of the HIPAA notice shown for the change).

      - `content_hash: string`

        Digest of the legal text that was accepted, identifying its version, as the actor's client reported it (not verified against a known document).

    - `created_at: optional string`

      When this activity occurred.

      format: date-time

    - `group_id: optional string or null`

      Tagged group ID for group-level overrides (null for org-level)

    - `group_name: optional string or null`

      Group name for group-level overrides

    - `installation_preference: optional string or null`

      New installation preference value (set only when action is an update; null for delete actions)

    - `organization_id: optional string or null`

      Organization ID this activity is associated with

    - `organization_uuid: optional string or null`

      Organization UUID where the activity occurred. Null when the activity is not tied to an organization (for example, login and logout events or calls to the Compliance API).

    - `plugin_id: optional string or null`

      Identifier of the plugin that had this name in this marketplace when the change was made. May be null or absent on activities recorded before this field was introduced, or when the plugin could not be found, for example because it had already been deleted.

    - `previous_installation_preference: optional string or null`

      Installation preference value before this change, at the same level (organization or group); absent when none was set before

  - `ClaudePluginReplaced object`

    Plugin was replaced.

    - `type: optional "claude_plugin_replaced"`

      default: claude_plugin_replaced

    - `actor: APIActor or UserActor or UnauthenticatedUserActor or 9 more`

      - `APIActor object`

        - `type: optional "api_actor"`

          default: api_actor

        - `api_key_id: string`

        - `ip_address: string`

        - `user_agent: string`

      - `UserActor object`

        - `type: optional "user_actor"`

          default: user_actor

        - `email_address: string`

          format: email

        - `ip_address: string`

        - `user_agent: string`

        - `user_id: string`

      - `UnauthenticatedUserActor object`

        - `type: optional "unauthenticated_user_actor"`

          default: unauthenticated_user_actor

        - `ip_address: string`

        - `user_agent: string`

        - `unauthenticated_email_address: optional string or null`

          format: email

      - `AnthropicActor object`

        - `type: optional "anthropic_actor"`

          default: anthropic_actor

        - `email_address: optional string or null`

          format: email

      - `SystemActor object`

        Automated background processing performed by Anthropic systems, acting
        without a user or customer credential.

        - `type: optional "system_actor"`

          default: system_actor

        - `service: optional string or null`

          Name of the automated process that performed the action, when known.

      - `AgentActor object`

        An agent acting under its own identity rather than a user's.

        - `type: optional "agent_actor"`

          default: agent_actor

        - `agent_id: string`

          The agent's ID, such as "cagt_01HX...".

      - `AdminAPIKeyActor object`

        - `type: optional "admin_api_key_actor"`

          default: admin_api_key_actor

        - `admin_api_key_id: string`

        - `ip_address: string`

        - `user_agent: string`

      - `ServiceAccountActor object`

        - `type: optional "service_account_actor"`

          default: service_account_actor

        - `ip_address: string`

        - `service_account_id: string`

        - `user_agent: string`

      - `ScimDirectorySyncActor object`

        - `type: optional "scim_directory_sync_actor"`

          default: scim_directory_sync_actor

        - `directory_id: string`

        - `workos_event_id: string`

        - `idp_connection_type: optional string or null`

      - `FederatedIdentityActor object`

        A federated external workload authenticated via a verified OIDC token.

        Carries the verified issuer, subject, and audience claims from the
        presented JWT.

        - `type: optional "federated_identity_actor"`

          default: federated_identity_actor

        - `issuer: string`

        - `subject: string`

        - `audience: optional array of string`

        - `ip_address: optional string or null`

        - `user_agent: optional string or null`

      - `FederatedActor object`

        An external identity asserted by a trusted provider — a cloud-provider
        gateway or a customer-registered federation issuer — acting without an
        Anthropic-provisioned account or service account.

        - `type: optional "federated_actor"`

          default: federated_actor

        - `provider: Aws or Azure or Gcp or Oidc`

          - `Aws object`

            Asserting party: the AWS account the organization is bound to.

            - `type: optional "aws"`

              default: aws

            - `account_id: string`

            - `signed_principal: string`

              The AWS-signed ARN of the IAM principal that requested the token.

          - `Azure object`

            Asserting party: the Azure subscription the organization is bound to.

            - `type: optional "azure"`

              default: azure

            - `subscription_id: string`

          - `Gcp object`

            Asserting party: the GCP project the organization is bound to.

            - `type: optional "gcp"`

              default: gcp

            - `project_number: string`

          - `Oidc object`

            Asserting party: a customer-registered OIDC federation issuer.

            - `type: optional "oidc"`

              default: oidc

            - `issuer: optional string or null`

              The federation issuer's URL. Null when the presented credential failed verification.

        - `ip_address: optional string or null`

        - `subject: optional string or null`

          The provider's verified identifier for the caller; its form depends on the provider.

        - `user_agent: optional string or null`

      - `AttestedDeviceActor object`

        An attested mobile device authenticated via Apple App Attest.

        - `type: optional "attested_device_actor"`

          default: attested_device_actor

        - `external_client_id: string`

        - `kid_hash: string`

        - `ip_address: optional string or null`

        - `user_agent: optional string or null`

    - `id: optional string`

      Unique identifier for the activity e.g. 'activity_abcd1234'

    - `created_at: optional string`

      When this activity occurred.

      format: date-time

    - `organization_id: optional string or null`

      Organization ID this activity is associated with

    - `organization_uuid: optional string or null`

      Organization UUID where the activity occurred. Null when the activity is not tied to an organization (for example, login and logout events or calls to the Compliance API).

    - `plugin_id: optional string or null`

    - `plugin_name: optional string or null`

  - `ClaudePluginSecurityScanCompleted object`

    A security scan of a plugin completed and produced a verdict.

    - `type: optional "claude_plugin_security_scan_completed"`

      default: claude_plugin_security_scan_completed

    - `actor: APIActor or UserActor or UnauthenticatedUserActor or 9 more`

      - `APIActor object`

        - `type: optional "api_actor"`

          default: api_actor

        - `api_key_id: string`

        - `ip_address: string`

        - `user_agent: string`

      - `UserActor object`

        - `type: optional "user_actor"`

          default: user_actor

        - `email_address: string`

          format: email

        - `ip_address: string`

        - `user_agent: string`

        - `user_id: string`

      - `UnauthenticatedUserActor object`

        - `type: optional "unauthenticated_user_actor"`

          default: unauthenticated_user_actor

        - `ip_address: string`

        - `user_agent: string`

        - `unauthenticated_email_address: optional string or null`

          format: email

      - `AnthropicActor object`

        - `type: optional "anthropic_actor"`

          default: anthropic_actor

        - `email_address: optional string or null`

          format: email

      - `SystemActor object`

        Automated background processing performed by Anthropic systems, acting
        without a user or customer credential.

        - `type: optional "system_actor"`

          default: system_actor

        - `service: optional string or null`

          Name of the automated process that performed the action, when known.

      - `AgentActor object`

        An agent acting under its own identity rather than a user's.

        - `type: optional "agent_actor"`

          default: agent_actor

        - `agent_id: string`

          The agent's ID, such as "cagt_01HX...".

      - `AdminAPIKeyActor object`

        - `type: optional "admin_api_key_actor"`

          default: admin_api_key_actor

        - `admin_api_key_id: string`

        - `ip_address: string`

        - `user_agent: string`

      - `ServiceAccountActor object`

        - `type: optional "service_account_actor"`

          default: service_account_actor

        - `ip_address: string`

        - `service_account_id: string`

        - `user_agent: string`

      - `ScimDirectorySyncActor object`

        - `type: optional "scim_directory_sync_actor"`

          default: scim_directory_sync_actor

        - `directory_id: string`

        - `workos_event_id: string`

        - `idp_connection_type: optional string or null`

      - `FederatedIdentityActor object`

        A federated external workload authenticated via a verified OIDC token.

        Carries the verified issuer, subject, and audience claims from the
        presented JWT.

        - `type: optional "federated_identity_actor"`

          default: federated_identity_actor

        - `issuer: string`

        - `subject: string`

        - `audience: optional array of string`

        - `ip_address: optional string or null`

        - `user_agent: optional string or null`

      - `FederatedActor object`

        An external identity asserted by a trusted provider — a cloud-provider
        gateway or a customer-registered federation issuer — acting without an
        Anthropic-provisioned account or service account.

        - `type: optional "federated_actor"`

          default: federated_actor

        - `provider: Aws or Azure or Gcp or Oidc`

          - `Aws object`

            Asserting party: the AWS account the organization is bound to.

            - `type: optional "aws"`

              default: aws

            - `account_id: string`

            - `signed_principal: string`

              The AWS-signed ARN of the IAM principal that requested the token.

          - `Azure object`

            Asserting party: the Azure subscription the organization is bound to.

            - `type: optional "azure"`

              default: azure

            - `subscription_id: string`

          - `Gcp object`

            Asserting party: the GCP project the organization is bound to.

            - `type: optional "gcp"`

              default: gcp

            - `project_number: string`

          - `Oidc object`

            Asserting party: a customer-registered OIDC federation issuer.

            - `type: optional "oidc"`

              default: oidc

            - `issuer: optional string or null`

              The federation issuer's URL. Null when the presented credential failed verification.

        - `ip_address: optional string or null`

        - `subject: optional string or null`

          The provider's verified identifier for the caller; its form depends on the provider.

        - `user_agent: optional string or null`

      - `AttestedDeviceActor object`

        An attested mobile device authenticated via Apple App Attest.

        - `type: optional "attested_device_actor"`

          default: attested_device_actor

        - `external_client_id: string`

        - `kid_hash: string`

        - `ip_address: optional string or null`

        - `user_agent: optional string or null`

    - `scan_id: string`

      Identifier of the security scan.

    - `verdict: "fail" or "pass" or "unknown" or 2 more`

      Verdict the scan produced.

      - `"fail"`

      - `"pass"`

      - `"unknown"`

      - `"unspecified"`

      - `"warn"`

    - `id: optional string`

      Unique identifier for the activity e.g. 'activity_abcd1234'

    - `created_at: optional string`

      When this activity occurred.

      format: date-time

    - `organization_id: optional string or null`

      Organization ID this activity is associated with

    - `organization_uuid: optional string or null`

      Organization UUID where the activity occurred. Null when the activity is not tied to an organization (for example, login and logout events or calls to the Compliance API).

    - `plugin_id: optional string or null`

      Identifier of the plugin that was scanned.

    - `plugin_name: optional string or null`

      Name of the plugin that was scanned.

    - `plugin_version: optional string or null`

      Version of the plugin that was scanned.

  - `ClaudePluginUpdated object`

    Plugin was updated.

    - `type: optional "claude_plugin_updated"`

      default: claude_plugin_updated

    - `actor: APIActor or UserActor or UnauthenticatedUserActor or 9 more`

      - `APIActor object`

        - `type: optional "api_actor"`

          default: api_actor

        - `api_key_id: string`

        - `ip_address: string`

        - `user_agent: string`

      - `UserActor object`

        - `type: optional "user_actor"`

          default: user_actor

        - `email_address: string`

          format: email

        - `ip_address: string`

        - `user_agent: string`

        - `user_id: string`

      - `UnauthenticatedUserActor object`

        - `type: optional "unauthenticated_user_actor"`

          default: unauthenticated_user_actor

        - `ip_address: string`

        - `user_agent: string`

        - `unauthenticated_email_address: optional string or null`

          format: email

      - `AnthropicActor object`

        - `type: optional "anthropic_actor"`

          default: anthropic_actor

        - `email_address: optional string or null`

          format: email

      - `SystemActor object`

        Automated background processing performed by Anthropic systems, acting
        without a user or customer credential.

        - `type: optional "system_actor"`

          default: system_actor

        - `service: optional string or null`

          Name of the automated process that performed the action, when known.

      - `AgentActor object`

        An agent acting under its own identity rather than a user's.

        - `type: optional "agent_actor"`

          default: agent_actor

        - `agent_id: string`

          The agent's ID, such as "cagt_01HX...".

      - `AdminAPIKeyActor object`

        - `type: optional "admin_api_key_actor"`

          default: admin_api_key_actor

        - `admin_api_key_id: string`

        - `ip_address: string`

        - `user_agent: string`

      - `ServiceAccountActor object`

        - `type: optional "service_account_actor"`

          default: service_account_actor

        - `ip_address: string`

        - `service_account_id: string`

        - `user_agent: string`

      - `ScimDirectorySyncActor object`

        - `type: optional "scim_directory_sync_actor"`

          default: scim_directory_sync_actor

        - `directory_id: string`

        - `workos_event_id: string`

        - `idp_connection_type: optional string or null`

      - `FederatedIdentityActor object`

        A federated external workload authenticated via a verified OIDC token.

        Carries the verified issuer, subject, and audience claims from the
        presented JWT.

        - `type: optional "federated_identity_actor"`

          default: federated_identity_actor

        - `issuer: string`

        - `subject: string`

        - `audience: optional array of string`

        - `ip_address: optional string or null`

        - `user_agent: optional string or null`

      - `FederatedActor object`

        An external identity asserted by a trusted provider — a cloud-provider
        gateway or a customer-registered federation issuer — acting without an
        Anthropic-provisioned account or service account.

        - `type: optional "federated_actor"`

          default: federated_actor

        - `provider: Aws or Azure or Gcp or Oidc`

          - `Aws object`

            Asserting party: the AWS account the organization is bound to.

            - `type: optional "aws"`

              default: aws

            - `account_id: string`

            - `signed_principal: string`

              The AWS-signed ARN of the IAM principal that requested the token.

          - `Azure object`

            Asserting party: the Azure subscription the organization is bound to.

            - `type: optional "azure"`

              default: azure

            - `subscription_id: string`

          - `Gcp object`

            Asserting party: the GCP project the organization is bound to.

            - `type: optional "gcp"`

              default: gcp

            - `project_number: string`

          - `Oidc object`

            Asserting party: a customer-registered OIDC federation issuer.

            - `type: optional "oidc"`

              default: oidc

            - `issuer: optional string or null`

              The federation issuer's URL. Null when the presented credential failed verification.

        - `ip_address: optional string or null`

        - `subject: optional string or null`

          The provider's verified identifier for the caller; its form depends on the provider.

        - `user_agent: optional string or null`

      - `AttestedDeviceActor object`

        An attested mobile device authenticated via Apple App Attest.

        - `type: optional "attested_device_actor"`

          default: attested_device_actor

        - `external_client_id: string`

        - `kid_hash: string`

        - `ip_address: optional string or null`

        - `user_agent: optional string or null`

    - `id: optional string`

      Unique identifier for the activity e.g. 'activity_abcd1234'

    - `created_at: optional string`

      When this activity occurred.

      format: date-time

    - `organization_id: optional string or null`

      Organization ID this activity is associated with

    - `organization_uuid: optional string or null`

      Organization UUID where the activity occurred. Null when the activity is not tied to an organization (for example, login and logout events or calls to the Compliance API).

    - `plugin_id: optional string or null`

    - `plugin_name: optional string or null`

  - `PrepaidAutoRechargeDisabled object`

    Auto-recharge was disabled for API prepaid org.

    - `type: optional "prepaid_auto_recharge_disabled"`

      default: prepaid_auto_recharge_disabled

    - `actor: APIActor or UserActor or UnauthenticatedUserActor or 9 more`

      - `APIActor object`

        - `type: optional "api_actor"`

          default: api_actor

        - `api_key_id: string`

        - `ip_address: string`

        - `user_agent: string`

      - `UserActor object`

        - `type: optional "user_actor"`

          default: user_actor

        - `email_address: string`

          format: email

        - `ip_address: string`

        - `user_agent: string`

        - `user_id: string`

      - `UnauthenticatedUserActor object`

        - `type: optional "unauthenticated_user_actor"`

          default: unauthenticated_user_actor

        - `ip_address: string`

        - `user_agent: string`

        - `unauthenticated_email_address: optional string or null`

          format: email

      - `AnthropicActor object`

        - `type: optional "anthropic_actor"`

          default: anthropic_actor

        - `email_address: optional string or null`

          format: email

      - `SystemActor object`

        Automated background processing performed by Anthropic systems, acting
        without a user or customer credential.

        - `type: optional "system_actor"`

          default: system_actor

        - `service: optional string or null`

          Name of the automated process that performed the action, when known.

      - `AgentActor object`

        An agent acting under its own identity rather than a user's.

        - `type: optional "agent_actor"`

          default: agent_actor

        - `agent_id: string`

          The agent's ID, such as "cagt_01HX...".

      - `AdminAPIKeyActor object`

        - `type: optional "admin_api_key_actor"`

          default: admin_api_key_actor

        - `admin_api_key_id: string`

        - `ip_address: string`

        - `user_agent: string`

      - `ServiceAccountActor object`

        - `type: optional "service_account_actor"`

          default: service_account_actor

        - `ip_address: string`

        - `service_account_id: string`

        - `user_agent: string`

      - `ScimDirectorySyncActor object`

        - `type: optional "scim_directory_sync_actor"`

          default: scim_directory_sync_actor

        - `directory_id: string`

        - `workos_event_id: string`

        - `idp_connection_type: optional string or null`

      - `FederatedIdentityActor object`

        A federated external workload authenticated via a verified OIDC token.

        Carries the verified issuer, subject, and audience claims from the
        presented JWT.

        - `type: optional "federated_identity_actor"`

          default: federated_identity_actor

        - `issuer: string`

        - `subject: string`

        - `audience: optional array of string`

        - `ip_address: optional string or null`

        - `user_agent: optional string or null`

      - `FederatedActor object`

        An external identity asserted by a trusted provider — a cloud-provider
        gateway or a customer-registered federation issuer — acting without an
        Anthropic-provisioned account or service account.

        - `type: optional "federated_actor"`

          default: federated_actor

        - `provider: Aws or Azure or Gcp or Oidc`

          - `Aws object`

            Asserting party: the AWS account the organization is bound to.

            - `type: optional "aws"`

              default: aws

            - `account_id: string`

            - `signed_principal: string`

              The AWS-signed ARN of the IAM principal that requested the token.

          - `Azure object`

            Asserting party: the Azure subscription the organization is bound to.

            - `type: optional "azure"`

              default: azure

            - `subscription_id: string`

          - `Gcp object`

            Asserting party: the GCP project the organization is bound to.

            - `type: optional "gcp"`

              default: gcp

            - `project_number: string`

          - `Oidc object`

            Asserting party: a customer-registered OIDC federation issuer.

            - `type: optional "oidc"`

              default: oidc

            - `issuer: optional string or null`

              The federation issuer's URL. Null when the presented credential failed verification.

        - `ip_address: optional string or null`

        - `subject: optional string or null`

          The provider's verified identifier for the caller; its form depends on the provider.

        - `user_agent: optional string or null`

      - `AttestedDeviceActor object`

        An attested mobile device authenticated via Apple App Attest.

        - `type: optional "attested_device_actor"`

          default: attested_device_actor

        - `external_client_id: string`

        - `kid_hash: string`

        - `ip_address: optional string or null`

        - `user_agent: optional string or null`

    - `id: optional string`

      Unique identifier for the activity e.g. 'activity_abcd1234'

    - `created_at: optional string`

      When this activity occurred.

      format: date-time

    - `organization_id: optional string or null`

      Organization ID this activity is associated with

    - `organization_uuid: optional string or null`

      Organization UUID where the activity occurred. Null when the activity is not tied to an organization (for example, login and logout events or calls to the Compliance API).

  - `PrepaidAutoRechargeUpdated object`

    Auto-recharge settings were updated for API prepaid org.

    - `type: optional "prepaid_auto_recharge_updated"`

      default: prepaid_auto_recharge_updated

    - `actor: APIActor or UserActor or UnauthenticatedUserActor or 9 more`

      - `APIActor object`

        - `type: optional "api_actor"`

          default: api_actor

        - `api_key_id: string`

        - `ip_address: string`

        - `user_agent: string`

      - `UserActor object`

        - `type: optional "user_actor"`

          default: user_actor

        - `email_address: string`

          format: email

        - `ip_address: string`

        - `user_agent: string`

        - `user_id: string`

      - `UnauthenticatedUserActor object`

        - `type: optional "unauthenticated_user_actor"`

          default: unauthenticated_user_actor

        - `ip_address: string`

        - `user_agent: string`

        - `unauthenticated_email_address: optional string or null`

          format: email

      - `AnthropicActor object`

        - `type: optional "anthropic_actor"`

          default: anthropic_actor

        - `email_address: optional string or null`

          format: email

      - `SystemActor object`

        Automated background processing performed by Anthropic systems, acting
        without a user or customer credential.

        - `type: optional "system_actor"`

          default: system_actor

        - `service: optional string or null`

          Name of the automated process that performed the action, when known.

      - `AgentActor object`

        An agent acting under its own identity rather than a user's.

        - `type: optional "agent_actor"`

          default: agent_actor

        - `agent_id: string`

          The agent's ID, such as "cagt_01HX...".

      - `AdminAPIKeyActor object`

        - `type: optional "admin_api_key_actor"`

          default: admin_api_key_actor

        - `admin_api_key_id: string`

        - `ip_address: string`

        - `user_agent: string`

      - `ServiceAccountActor object`

        - `type: optional "service_account_actor"`

          default: service_account_actor

        - `ip_address: string`

        - `service_account_id: string`

        - `user_agent: string`

      - `ScimDirectorySyncActor object`

        - `type: optional "scim_directory_sync_actor"`

          default: scim_directory_sync_actor

        - `directory_id: string`

        - `workos_event_id: string`

        - `idp_connection_type: optional string or null`

      - `FederatedIdentityActor object`

        A federated external workload authenticated via a verified OIDC token.

        Carries the verified issuer, subject, and audience claims from the
        presented JWT.

        - `type: optional "federated_identity_actor"`

          default: federated_identity_actor

        - `issuer: string`

        - `subject: string`

        - `audience: optional array of string`

        - `ip_address: optional string or null`

        - `user_agent: optional string or null`

      - `FederatedActor object`

        An external identity asserted by a trusted provider — a cloud-provider
        gateway or a customer-registered federation issuer — acting without an
        Anthropic-provisioned account or service account.

        - `type: optional "federated_actor"`

          default: federated_actor

        - `provider: Aws or Azure or Gcp or Oidc`

          - `Aws object`

            Asserting party: the AWS account the organization is bound to.

            - `type: optional "aws"`

              default: aws

            - `account_id: string`

            - `signed_principal: string`

              The AWS-signed ARN of the IAM principal that requested the token.

          - `Azure object`

            Asserting party: the Azure subscription the organization is bound to.

            - `type: optional "azure"`

              default: azure

            - `subscription_id: string`

          - `Gcp object`

            Asserting party: the GCP project the organization is bound to.

            - `type: optional "gcp"`

              default: gcp

            - `project_number: string`

          - `Oidc object`

            Asserting party: a customer-registered OIDC federation issuer.

            - `type: optional "oidc"`

              default: oidc

            - `issuer: optional string or null`

              The federation issuer's URL. Null when the presented credential failed verification.

        - `ip_address: optional string or null`

        - `subject: optional string or null`

          The provider's verified identifier for the caller; its form depends on the provider.

        - `user_agent: optional string or null`

      - `AttestedDeviceActor object`

        An attested mobile device authenticated via Apple App Attest.

        - `type: optional "attested_device_actor"`

          default: attested_device_actor

        - `external_client_id: string`

        - `kid_hash: string`

        - `ip_address: optional string or null`

        - `user_agent: optional string or null`

    - `id: optional string`

      Unique identifier for the activity e.g. 'activity_abcd1234'

    - `created_at: optional string`

      When this activity occurred.

      format: date-time

    - `organization_id: optional string or null`

      Organization ID this activity is associated with

    - `organization_uuid: optional string or null`

      Organization UUID where the activity occurred. Null when the activity is not tied to an organization (for example, login and logout events or calls to the Compliance API).

    - `target_amount: optional number or null`

      Target recharge amount in minor units.

    - `threshold_amount: optional number or null`

      Threshold amount to trigger recharge in minor units.

  - `PrepaidExtraUsageAutoReloadDisabled object`

    Prepaid usage credit auto-reload was disabled.

    - `type: optional "prepaid_extra_usage_auto_reload_disabled"`

      default: prepaid_extra_usage_auto_reload_disabled

    - `actor: APIActor or UserActor or UnauthenticatedUserActor or 9 more`

      - `APIActor object`

        - `type: optional "api_actor"`

          default: api_actor

        - `api_key_id: string`

        - `ip_address: string`

        - `user_agent: string`

      - `UserActor object`

        - `type: optional "user_actor"`

          default: user_actor

        - `email_address: string`

          format: email

        - `ip_address: string`

        - `user_agent: string`

        - `user_id: string`

      - `UnauthenticatedUserActor object`

        - `type: optional "unauthenticated_user_actor"`

          default: unauthenticated_user_actor

        - `ip_address: string`

        - `user_agent: string`

        - `unauthenticated_email_address: optional string or null`

          format: email

      - `AnthropicActor object`

        - `type: optional "anthropic_actor"`

          default: anthropic_actor

        - `email_address: optional string or null`

          format: email

      - `SystemActor object`

        Automated background processing performed by Anthropic systems, acting
        without a user or customer credential.

        - `type: optional "system_actor"`

          default: system_actor

        - `service: optional string or null`

          Name of the automated process that performed the action, when known.

      - `AgentActor object`

        An agent acting under its own identity rather than a user's.

        - `type: optional "agent_actor"`

          default: agent_actor

        - `agent_id: string`

          The agent's ID, such as "cagt_01HX...".

      - `AdminAPIKeyActor object`

        - `type: optional "admin_api_key_actor"`

          default: admin_api_key_actor

        - `admin_api_key_id: string`

        - `ip_address: string`

        - `user_agent: string`

      - `ServiceAccountActor object`

        - `type: optional "service_account_actor"`

          default: service_account_actor

        - `ip_address: string`

        - `service_account_id: string`

        - `user_agent: string`

      - `ScimDirectorySyncActor object`

        - `type: optional "scim_directory_sync_actor"`

          default: scim_directory_sync_actor

        - `directory_id: string`

        - `workos_event_id: string`

        - `idp_connection_type: optional string or null`

      - `FederatedIdentityActor object`

        A federated external workload authenticated via a verified OIDC token.

        Carries the verified issuer, subject, and audience claims from the
        presented JWT.

        - `type: optional "federated_identity_actor"`

          default: federated_identity_actor

        - `issuer: string`

        - `subject: string`

        - `audience: optional array of string`

        - `ip_address: optional string or null`

        - `user_agent: optional string or null`

      - `FederatedActor object`

        An external identity asserted by a trusted provider — a cloud-provider
        gateway or a customer-registered federation issuer — acting without an
        Anthropic-provisioned account or service account.

        - `type: optional "federated_actor"`

          default: federated_actor

        - `provider: Aws or Azure or Gcp or Oidc`

          - `Aws object`

            Asserting party: the AWS account the organization is bound to.

            - `type: optional "aws"`

              default: aws

            - `account_id: string`

            - `signed_principal: string`

              The AWS-signed ARN of the IAM principal that requested the token.

          - `Azure object`

            Asserting party: the Azure subscription the organization is bound to.

            - `type: optional "azure"`

              default: azure

            - `subscription_id: string`

          - `Gcp object`

            Asserting party: the GCP project the organization is bound to.

            - `type: optional "gcp"`

              default: gcp

            - `project_number: string`

          - `Oidc object`

            Asserting party: a customer-registered OIDC federation issuer.

            - `type: optional "oidc"`

              default: oidc

            - `issuer: optional string or null`

              The federation issuer's URL. Null when the presented credential failed verification.

        - `ip_address: optional string or null`

        - `subject: optional string or null`

          The provider's verified identifier for the caller; its form depends on the provider.

        - `user_agent: optional string or null`

      - `AttestedDeviceActor object`

        An attested mobile device authenticated via Apple App Attest.

        - `type: optional "attested_device_actor"`

          default: attested_device_actor

        - `external_client_id: string`

        - `kid_hash: string`

        - `ip_address: optional string or null`

        - `user_agent: optional string or null`

    - `id: optional string`

      Unique identifier for the activity e.g. 'activity_abcd1234'

    - `created_at: optional string`

      When this activity occurred.

      format: date-time

    - `organization_id: optional string or null`

      Organization ID this activity is associated with

    - `organization_uuid: optional string or null`

      Organization UUID where the activity occurred. Null when the activity is not tied to an organization (for example, login and logout events or calls to the Compliance API).

  - `PrepaidExtraUsageAutoReloadEnabled object`

    Prepaid usage credit auto-reload was enabled.

    - `type: optional "prepaid_extra_usage_auto_reload_enabled"`

      default: prepaid_extra_usage_auto_reload_enabled

    - `actor: APIActor or UserActor or UnauthenticatedUserActor or 9 more`

      - `APIActor object`

        - `type: optional "api_actor"`

          default: api_actor

        - `api_key_id: string`

        - `ip_address: string`

        - `user_agent: string`

      - `UserActor object`

        - `type: optional "user_actor"`

          default: user_actor

        - `email_address: string`

          format: email

        - `ip_address: string`

        - `user_agent: string`

        - `user_id: string`

      - `UnauthenticatedUserActor object`

        - `type: optional "unauthenticated_user_actor"`

          default: unauthenticated_user_actor

        - `ip_address: string`

        - `user_agent: string`

        - `unauthenticated_email_address: optional string or null`

          format: email

      - `AnthropicActor object`

        - `type: optional "anthropic_actor"`

          default: anthropic_actor

        - `email_address: optional string or null`

          format: email

      - `SystemActor object`

        Automated background processing performed by Anthropic systems, acting
        without a user or customer credential.

        - `type: optional "system_actor"`

          default: system_actor

        - `service: optional string or null`

          Name of the automated process that performed the action, when known.

      - `AgentActor object`

        An agent acting under its own identity rather than a user's.

        - `type: optional "agent_actor"`

          default: agent_actor

        - `agent_id: string`

          The agent's ID, such as "cagt_01HX...".

      - `AdminAPIKeyActor object`

        - `type: optional "admin_api_key_actor"`

          default: admin_api_key_actor

        - `admin_api_key_id: string`

        - `ip_address: string`

        - `user_agent: string`

      - `ServiceAccountActor object`

        - `type: optional "service_account_actor"`

          default: service_account_actor

        - `ip_address: string`

        - `service_account_id: string`

        - `user_agent: string`

      - `ScimDirectorySyncActor object`

        - `type: optional "scim_directory_sync_actor"`

          default: scim_directory_sync_actor

        - `directory_id: string`

        - `workos_event_id: string`

        - `idp_connection_type: optional string or null`

      - `FederatedIdentityActor object`

        A federated external workload authenticated via a verified OIDC token.

        Carries the verified issuer, subject, and audience claims from the
        presented JWT.

        - `type: optional "federated_identity_actor"`

          default: federated_identity_actor

        - `issuer: string`

        - `subject: string`

        - `audience: optional array of string`

        - `ip_address: optional string or null`

        - `user_agent: optional string or null`

      - `FederatedActor object`

        An external identity asserted by a trusted provider — a cloud-provider
        gateway or a customer-registered federation issuer — acting without an
        Anthropic-provisioned account or service account.

        - `type: optional "federated_actor"`

          default: federated_actor

        - `provider: Aws or Azure or Gcp or Oidc`

          - `Aws object`

            Asserting party: the AWS account the organization is bound to.

            - `type: optional "aws"`

              default: aws

            - `account_id: string`

            - `signed_principal: string`

              The AWS-signed ARN of the IAM principal that requested the token.

          - `Azure object`

            Asserting party: the Azure subscription the organization is bound to.

            - `type: optional "azure"`

              default: azure

            - `subscription_id: string`

          - `Gcp object`

            Asserting party: the GCP project the organization is bound to.

            - `type: optional "gcp"`

              default: gcp

            - `project_number: string`

          - `Oidc object`

            Asserting party: a customer-registered OIDC federation issuer.

            - `type: optional "oidc"`

              default: oidc

            - `issuer: optional string or null`

              The federation issuer's URL. Null when the presented credential failed verification.

        - `ip_address: optional string or null`

        - `subject: optional string or null`

          The provider's verified identifier for the caller; its form depends on the provider.

        - `user_agent: optional string or null`

      - `AttestedDeviceActor object`

        An attested mobile device authenticated via Apple App Attest.

        - `type: optional "attested_device_actor"`

          default: attested_device_actor

        - `external_client_id: string`

        - `kid_hash: string`

        - `ip_address: optional string or null`

        - `user_agent: optional string or null`

    - `id: optional string`

      Unique identifier for the activity e.g. 'activity_abcd1234'

    - `created_at: optional string`

      When this activity occurred.

      format: date-time

    - `organization_id: optional string or null`

      Organization ID this activity is associated with

    - `organization_uuid: optional string or null`

      Organization UUID where the activity occurred. Null when the activity is not tied to an organization (for example, login and logout events or calls to the Compliance API).

  - `PrepaidExtraUsageAutoReloadSettingsUpdated object`

    Prepaid usage credit auto-reload settings were updated.

    - `type: optional "prepaid_extra_usage_auto_reload_settings_updated"`

      default: prepaid_extra_usage_auto_reload_settings_updated

    - `actor: APIActor or UserActor or UnauthenticatedUserActor or 9 more`

      - `APIActor object`

        - `type: optional "api_actor"`

          default: api_actor

        - `api_key_id: string`

        - `ip_address: string`

        - `user_agent: string`

      - `UserActor object`

        - `type: optional "user_actor"`

          default: user_actor

        - `email_address: string`

          format: email

        - `ip_address: string`

        - `user_agent: string`

        - `user_id: string`

      - `UnauthenticatedUserActor object`

        - `type: optional "unauthenticated_user_actor"`

          default: unauthenticated_user_actor

        - `ip_address: string`

        - `user_agent: string`

        - `unauthenticated_email_address: optional string or null`

          format: email

      - `AnthropicActor object`

        - `type: optional "anthropic_actor"`

          default: anthropic_actor

        - `email_address: optional string or null`

          format: email

      - `SystemActor object`

        Automated background processing performed by Anthropic systems, acting
        without a user or customer credential.

        - `type: optional "system_actor"`

          default: system_actor

        - `service: optional string or null`

          Name of the automated process that performed the action, when known.

      - `AgentActor object`

        An agent acting under its own identity rather than a user's.

        - `type: optional "agent_actor"`

          default: agent_actor

        - `agent_id: string`

          The agent's ID, such as "cagt_01HX...".

      - `AdminAPIKeyActor object`

        - `type: optional "admin_api_key_actor"`

          default: admin_api_key_actor

        - `admin_api_key_id: string`

        - `ip_address: string`

        - `user_agent: string`

      - `ServiceAccountActor object`

        - `type: optional "service_account_actor"`

          default: service_account_actor

        - `ip_address: string`

        - `service_account_id: string`

        - `user_agent: string`

      - `ScimDirectorySyncActor object`

        - `type: optional "scim_directory_sync_actor"`

          default: scim_directory_sync_actor

        - `directory_id: string`

        - `workos_event_id: string`

        - `idp_connection_type: optional string or null`

      - `FederatedIdentityActor object`

        A federated external workload authenticated via a verified OIDC token.

        Carries the verified issuer, subject, and audience claims from the
        presented JWT.

        - `type: optional "federated_identity_actor"`

          default: federated_identity_actor

        - `issuer: string`

        - `subject: string`

        - `audience: optional array of string`

        - `ip_address: optional string or null`

        - `user_agent: optional string or null`

      - `FederatedActor object`

        An external identity asserted by a trusted provider — a cloud-provider
        gateway or a customer-registered federation issuer — acting without an
        Anthropic-provisioned account or service account.

        - `type: optional "federated_actor"`

          default: federated_actor

        - `provider: Aws or Azure or Gcp or Oidc`

          - `Aws object`

            Asserting party: the AWS account the organization is bound to.

            - `type: optional "aws"`

              default: aws

            - `account_id: string`

            - `signed_principal: string`

              The AWS-signed ARN of the IAM principal that requested the token.

          - `Azure object`

            Asserting party: the Azure subscription the organization is bound to.

            - `type: optional "azure"`

              default: azure

            - `subscription_id: string`

          - `Gcp object`

            Asserting party: the GCP project the organization is bound to.

            - `type: optional "gcp"`

              default: gcp

            - `project_number: string`

          - `Oidc object`

            Asserting party: a customer-registered OIDC federation issuer.

            - `type: optional "oidc"`

              default: oidc

            - `issuer: optional string or null`

              The federation issuer's URL. Null when the presented credential failed verification.

        - `ip_address: optional string or null`

        - `subject: optional string or null`

          The provider's verified identifier for the caller; its form depends on the provider.

        - `user_agent: optional string or null`

      - `AttestedDeviceActor object`

        An attested mobile device authenticated via Apple App Attest.

        - `type: optional "attested_device_actor"`

          default: attested_device_actor

        - `external_client_id: string`

        - `kid_hash: string`

        - `ip_address: optional string or null`

        - `user_agent: optional string or null`

    - `id: optional string`

      Unique identifier for the activity e.g. 'activity_abcd1234'

    - `created_at: optional string`

      When this activity occurred.

      format: date-time

    - `organization_id: optional string or null`

      Organization ID this activity is associated with

    - `organization_uuid: optional string or null`

      Organization UUID where the activity occurred. Null when the activity is not tied to an organization (for example, login and logout events or calls to the Compliance API).

  - `PrimaryOwnerTransferred object`

    Primary owner role was transferred to another org member.

    - `type: optional "primary_owner_transferred"`

      default: primary_owner_transferred

    - `actor: APIActor or UserActor or UnauthenticatedUserActor or 9 more`

      - `APIActor object`

        - `type: optional "api_actor"`

          default: api_actor

        - `api_key_id: string`

        - `ip_address: string`

        - `user_agent: string`

      - `UserActor object`

        - `type: optional "user_actor"`

          default: user_actor

        - `email_address: string`

          format: email

        - `ip_address: string`

        - `user_agent: string`

        - `user_id: string`

      - `UnauthenticatedUserActor object`

        - `type: optional "unauthenticated_user_actor"`

          default: unauthenticated_user_actor

        - `ip_address: string`

        - `user_agent: string`

        - `unauthenticated_email_address: optional string or null`

          format: email

      - `AnthropicActor object`

        - `type: optional "anthropic_actor"`

          default: anthropic_actor

        - `email_address: optional string or null`

          format: email

      - `SystemActor object`

        Automated background processing performed by Anthropic systems, acting
        without a user or customer credential.

        - `type: optional "system_actor"`

          default: system_actor

        - `service: optional string or null`

          Name of the automated process that performed the action, when known.

      - `AgentActor object`

        An agent acting under its own identity rather than a user's.

        - `type: optional "agent_actor"`

          default: agent_actor

        - `agent_id: string`

          The agent's ID, such as "cagt_01HX...".

      - `AdminAPIKeyActor object`

        - `type: optional "admin_api_key_actor"`

          default: admin_api_key_actor

        - `admin_api_key_id: string`

        - `ip_address: string`

        - `user_agent: string`

      - `ServiceAccountActor object`

        - `type: optional "service_account_actor"`

          default: service_account_actor

        - `ip_address: string`

        - `service_account_id: string`

        - `user_agent: string`

      - `ScimDirectorySyncActor object`

        - `type: optional "scim_directory_sync_actor"`

          default: scim_directory_sync_actor

        - `directory_id: string`

        - `workos_event_id: string`

        - `idp_connection_type: optional string or null`

      - `FederatedIdentityActor object`

        A federated external workload authenticated via a verified OIDC token.

        Carries the verified issuer, subject, and audience claims from the
        presented JWT.

        - `type: optional "federated_identity_actor"`

          default: federated_identity_actor

        - `issuer: string`

        - `subject: string`

        - `audience: optional array of string`

        - `ip_address: optional string or null`

        - `user_agent: optional string or null`

      - `FederatedActor object`

        An external identity asserted by a trusted provider — a cloud-provider
        gateway or a customer-registered federation issuer — acting without an
        Anthropic-provisioned account or service account.

        - `type: optional "federated_actor"`

          default: federated_actor

        - `provider: Aws or Azure or Gcp or Oidc`

          - `Aws object`

            Asserting party: the AWS account the organization is bound to.

            - `type: optional "aws"`

              default: aws

            - `account_id: string`

            - `signed_principal: string`

              The AWS-signed ARN of the IAM principal that requested the token.

          - `Azure object`

            Asserting party: the Azure subscription the organization is bound to.

            - `type: optional "azure"`

              default: azure

            - `subscription_id: string`

          - `Gcp object`

            Asserting party: the GCP project the organization is bound to.

            - `type: optional "gcp"`

              default: gcp

            - `project_number: string`

          - `Oidc object`

            Asserting party: a customer-registered OIDC federation issuer.

            - `type: optional "oidc"`

              default: oidc

            - `issuer: optional string or null`

              The federation issuer's URL. Null when the presented credential failed verification.

        - `ip_address: optional string or null`

        - `subject: optional string or null`

          The provider's verified identifier for the caller; its form depends on the provider.

        - `user_agent: optional string or null`

      - `AttestedDeviceActor object`

        An attested mobile device authenticated via Apple App Attest.

        - `type: optional "attested_device_actor"`

          default: attested_device_actor

        - `external_client_id: string`

        - `kid_hash: string`

        - `ip_address: optional string or null`

        - `user_agent: optional string or null`

    - `new_owner_id: string`

      Tagged ID of the member who became the primary owner.

    - `previous_owner_id: string`

      Tagged ID of the member who was the primary owner before the transfer.

    - `id: optional string`

      Unique identifier for the activity e.g. 'activity_abcd1234'

    - `created_at: optional string`

      When this activity occurred.

      format: date-time

    - `organization_id: optional string or null`

      Organization ID this activity is associated with

    - `organization_uuid: optional string or null`

      Organization UUID where the activity occurred. Null when the activity is not tied to an organization (for example, login and logout events or calls to the Compliance API).

  - `ClaudeProjectArchived object`

    A Claude project was archived.

    - `type: optional "claude_project_archived"`

      default: claude_project_archived

    - `actor: APIActor or UserActor or UnauthenticatedUserActor or 9 more`

      - `APIActor object`

        - `type: optional "api_actor"`

          default: api_actor

        - `api_key_id: string`

        - `ip_address: string`

        - `user_agent: string`

      - `UserActor object`

        - `type: optional "user_actor"`

          default: user_actor

        - `email_address: string`

          format: email

        - `ip_address: string`

        - `user_agent: string`

        - `user_id: string`

      - `UnauthenticatedUserActor object`

        - `type: optional "unauthenticated_user_actor"`

          default: unauthenticated_user_actor

        - `ip_address: string`

        - `user_agent: string`

        - `unauthenticated_email_address: optional string or null`

          format: email

      - `AnthropicActor object`

        - `type: optional "anthropic_actor"`

          default: anthropic_actor

        - `email_address: optional string or null`

          format: email

      - `SystemActor object`

        Automated background processing performed by Anthropic systems, acting
        without a user or customer credential.

        - `type: optional "system_actor"`

          default: system_actor

        - `service: optional string or null`

          Name of the automated process that performed the action, when known.

      - `AgentActor object`

        An agent acting under its own identity rather than a user's.

        - `type: optional "agent_actor"`

          default: agent_actor

        - `agent_id: string`

          The agent's ID, such as "cagt_01HX...".

      - `AdminAPIKeyActor object`

        - `type: optional "admin_api_key_actor"`

          default: admin_api_key_actor

        - `admin_api_key_id: string`

        - `ip_address: string`

        - `user_agent: string`

      - `ServiceAccountActor object`

        - `type: optional "service_account_actor"`

          default: service_account_actor

        - `ip_address: string`

        - `service_account_id: string`

        - `user_agent: string`

      - `ScimDirectorySyncActor object`

        - `type: optional "scim_directory_sync_actor"`

          default: scim_directory_sync_actor

        - `directory_id: string`

        - `workos_event_id: string`

        - `idp_connection_type: optional string or null`

      - `FederatedIdentityActor object`

        A federated external workload authenticated via a verified OIDC token.

        Carries the verified issuer, subject, and audience claims from the
        presented JWT.

        - `type: optional "federated_identity_actor"`

          default: federated_identity_actor

        - `issuer: string`

        - `subject: string`

        - `audience: optional array of string`

        - `ip_address: optional string or null`

        - `user_agent: optional string or null`

      - `FederatedActor object`

        An external identity asserted by a trusted provider — a cloud-provider
        gateway or a customer-registered federation issuer — acting without an
        Anthropic-provisioned account or service account.

        - `type: optional "federated_actor"`

          default: federated_actor

        - `provider: Aws or Azure or Gcp or Oidc`

          - `Aws object`

            Asserting party: the AWS account the organization is bound to.

            - `type: optional "aws"`

              default: aws

            - `account_id: string`

            - `signed_principal: string`

              The AWS-signed ARN of the IAM principal that requested the token.

          - `Azure object`

            Asserting party: the Azure subscription the organization is bound to.

            - `type: optional "azure"`

              default: azure

            - `subscription_id: string`

          - `Gcp object`

            Asserting party: the GCP project the organization is bound to.

            - `type: optional "gcp"`

              default: gcp

            - `project_number: string`

          - `Oidc object`

            Asserting party: a customer-registered OIDC federation issuer.

            - `type: optional "oidc"`

              default: oidc

            - `issuer: optional string or null`

              The federation issuer's URL. Null when the presented credential failed verification.

        - `ip_address: optional string or null`

        - `subject: optional string or null`

          The provider's verified identifier for the caller; its form depends on the provider.

        - `user_agent: optional string or null`

      - `AttestedDeviceActor object`

        An attested mobile device authenticated via Apple App Attest.

        - `type: optional "attested_device_actor"`

          default: attested_device_actor

        - `external_client_id: string`

        - `kid_hash: string`

        - `ip_address: optional string or null`

        - `user_agent: optional string or null`

    - `claude_project_id: string`

      Tagged ID of the project that was archived, e.g. "claude_proj_01HX...".

    - `id: optional string`

      Unique identifier for the activity e.g. 'activity_abcd1234'

    - `created_at: optional string`

      When this activity occurred.

      format: date-time

    - `organization_id: optional string or null`

      Organization ID this activity is associated with

    - `organization_uuid: optional string or null`

      Organization UUID where the activity occurred. Null when the activity is not tied to an organization (for example, login and logout events or calls to the Compliance API).

  - `ClaudeProjectCreated object`

    A Claude project was created.

    - `type: optional "claude_project_created"`

      default: claude_project_created

    - `actor: APIActor or UserActor or UnauthenticatedUserActor or 9 more`

      - `APIActor object`

        - `type: optional "api_actor"`

          default: api_actor

        - `api_key_id: string`

        - `ip_address: string`

        - `user_agent: string`

      - `UserActor object`

        - `type: optional "user_actor"`

          default: user_actor

        - `email_address: string`

          format: email

        - `ip_address: string`

        - `user_agent: string`

        - `user_id: string`

      - `UnauthenticatedUserActor object`

        - `type: optional "unauthenticated_user_actor"`

          default: unauthenticated_user_actor

        - `ip_address: string`

        - `user_agent: string`

        - `unauthenticated_email_address: optional string or null`

          format: email

      - `AnthropicActor object`

        - `type: optional "anthropic_actor"`

          default: anthropic_actor

        - `email_address: optional string or null`

          format: email

      - `SystemActor object`

        Automated background processing performed by Anthropic systems, acting
        without a user or customer credential.

        - `type: optional "system_actor"`

          default: system_actor

        - `service: optional string or null`

          Name of the automated process that performed the action, when known.

      - `AgentActor object`

        An agent acting under its own identity rather than a user's.

        - `type: optional "agent_actor"`

          default: agent_actor

        - `agent_id: string`

          The agent's ID, such as "cagt_01HX...".

      - `AdminAPIKeyActor object`

        - `type: optional "admin_api_key_actor"`

          default: admin_api_key_actor

        - `admin_api_key_id: string`

        - `ip_address: string`

        - `user_agent: string`

      - `ServiceAccountActor object`

        - `type: optional "service_account_actor"`

          default: service_account_actor

        - `ip_address: string`

        - `service_account_id: string`

        - `user_agent: string`

      - `ScimDirectorySyncActor object`

        - `type: optional "scim_directory_sync_actor"`

          default: scim_directory_sync_actor

        - `directory_id: string`

        - `workos_event_id: string`

        - `idp_connection_type: optional string or null`

      - `FederatedIdentityActor object`

        A federated external workload authenticated via a verified OIDC token.

        Carries the verified issuer, subject, and audience claims from the
        presented JWT.

        - `type: optional "federated_identity_actor"`

          default: federated_identity_actor

        - `issuer: string`

        - `subject: string`

        - `audience: optional array of string`

        - `ip_address: optional string or null`

        - `user_agent: optional string or null`

      - `FederatedActor object`

        An external identity asserted by a trusted provider — a cloud-provider
        gateway or a customer-registered federation issuer — acting without an
        Anthropic-provisioned account or service account.

        - `type: optional "federated_actor"`

          default: federated_actor

        - `provider: Aws or Azure or Gcp or Oidc`

          - `Aws object`

            Asserting party: the AWS account the organization is bound to.

            - `type: optional "aws"`

              default: aws

            - `account_id: string`

            - `signed_principal: string`

              The AWS-signed ARN of the IAM principal that requested the token.

          - `Azure object`

            Asserting party: the Azure subscription the organization is bound to.

            - `type: optional "azure"`

              default: azure

            - `subscription_id: string`

          - `Gcp object`

            Asserting party: the GCP project the organization is bound to.

            - `type: optional "gcp"`

              default: gcp

            - `project_number: string`

          - `Oidc object`

            Asserting party: a customer-registered OIDC federation issuer.

            - `type: optional "oidc"`

              default: oidc

            - `issuer: optional string or null`

              The federation issuer's URL. Null when the presented credential failed verification.

        - `ip_address: optional string or null`

        - `subject: optional string or null`

          The provider's verified identifier for the caller; its form depends on the provider.

        - `user_agent: optional string or null`

      - `AttestedDeviceActor object`

        An attested mobile device authenticated via Apple App Attest.

        - `type: optional "attested_device_actor"`

          default: attested_device_actor

        - `external_client_id: string`

        - `kid_hash: string`

        - `ip_address: optional string or null`

        - `user_agent: optional string or null`

    - `claude_project_id: string`

      Tagged ID of the project that was created, e.g. "claude_proj_01HX...".

    - `id: optional string`

      Unique identifier for the activity e.g. 'activity_abcd1234'

    - `created_at: optional string`

      When this activity occurred.

      format: date-time

    - `organization_id: optional string or null`

      Organization ID this activity is associated with

    - `organization_uuid: optional string or null`

      Organization UUID where the activity occurred. Null when the activity is not tied to an organization (for example, login and logout events or calls to the Compliance API).

  - `ClaudeProjectDeleted object`

    A Claude project was deleted.

    - `type: optional "claude_project_deleted"`

      default: claude_project_deleted

    - `actor: APIActor or UserActor or UnauthenticatedUserActor or 9 more`

      - `APIActor object`

        - `type: optional "api_actor"`

          default: api_actor

        - `api_key_id: string`

        - `ip_address: string`

        - `user_agent: string`

      - `UserActor object`

        - `type: optional "user_actor"`

          default: user_actor

        - `email_address: string`

          format: email

        - `ip_address: string`

        - `user_agent: string`

        - `user_id: string`

      - `UnauthenticatedUserActor object`

        - `type: optional "unauthenticated_user_actor"`

          default: unauthenticated_user_actor

        - `ip_address: string`

        - `user_agent: string`

        - `unauthenticated_email_address: optional string or null`

          format: email

      - `AnthropicActor object`

        - `type: optional "anthropic_actor"`

          default: anthropic_actor

        - `email_address: optional string or null`

          format: email

      - `SystemActor object`

        Automated background processing performed by Anthropic systems, acting
        without a user or customer credential.

        - `type: optional "system_actor"`

          default: system_actor

        - `service: optional string or null`

          Name of the automated process that performed the action, when known.

      - `AgentActor object`

        An agent acting under its own identity rather than a user's.

        - `type: optional "agent_actor"`

          default: agent_actor

        - `agent_id: string`

          The agent's ID, such as "cagt_01HX...".

      - `AdminAPIKeyActor object`

        - `type: optional "admin_api_key_actor"`

          default: admin_api_key_actor

        - `admin_api_key_id: string`

        - `ip_address: string`

        - `user_agent: string`

      - `ServiceAccountActor object`

        - `type: optional "service_account_actor"`

          default: service_account_actor

        - `ip_address: string`

        - `service_account_id: string`

        - `user_agent: string`

      - `ScimDirectorySyncActor object`

        - `type: optional "scim_directory_sync_actor"`

          default: scim_directory_sync_actor

        - `directory_id: string`

        - `workos_event_id: string`

        - `idp_connection_type: optional string or null`

      - `FederatedIdentityActor object`

        A federated external workload authenticated via a verified OIDC token.

        Carries the verified issuer, subject, and audience claims from the
        presented JWT.

        - `type: optional "federated_identity_actor"`

          default: federated_identity_actor

        - `issuer: string`

        - `subject: string`

        - `audience: optional array of string`

        - `ip_address: optional string or null`

        - `user_agent: optional string or null`

      - `FederatedActor object`

        An external identity asserted by a trusted provider — a cloud-provider
        gateway or a customer-registered federation issuer — acting without an
        Anthropic-provisioned account or service account.

        - `type: optional "federated_actor"`

          default: federated_actor

        - `provider: Aws or Azure or Gcp or Oidc`

          - `Aws object`

            Asserting party: the AWS account the organization is bound to.

            - `type: optional "aws"`

              default: aws

            - `account_id: string`

            - `signed_principal: string`

              The AWS-signed ARN of the IAM principal that requested the token.

          - `Azure object`

            Asserting party: the Azure subscription the organization is bound to.

            - `type: optional "azure"`

              default: azure

            - `subscription_id: string`

          - `Gcp object`

            Asserting party: the GCP project the organization is bound to.

            - `type: optional "gcp"`

              default: gcp

            - `project_number: string`

          - `Oidc object`

            Asserting party: a customer-registered OIDC federation issuer.

            - `type: optional "oidc"`

              default: oidc

            - `issuer: optional string or null`

              The federation issuer's URL. Null when the presented credential failed verification.

        - `ip_address: optional string or null`

        - `subject: optional string or null`

          The provider's verified identifier for the caller; its form depends on the provider.

        - `user_agent: optional string or null`

      - `AttestedDeviceActor object`

        An attested mobile device authenticated via Apple App Attest.

        - `type: optional "attested_device_actor"`

          default: attested_device_actor

        - `external_client_id: string`

        - `kid_hash: string`

        - `ip_address: optional string or null`

        - `user_agent: optional string or null`

    - `claude_project_id: string`

      Tagged ID of the project that was deleted, e.g. "claude_proj_01HX...".

    - `id: optional string`

      Unique identifier for the activity e.g. 'activity_abcd1234'

    - `created_at: optional string`

      When this activity occurred.

      format: date-time

    - `organization_id: optional string or null`

      Organization ID this activity is associated with

    - `organization_uuid: optional string or null`

      Organization UUID where the activity occurred. Null when the activity is not tied to an organization (for example, login and logout events or calls to the Compliance API).

  - `ClaudeProjectDocumentAccessFailed object`

    An attempt to access a document in a Claude project failed.

    - `type: optional "claude_project_document_access_failed"`

      default: claude_project_document_access_failed

    - `actor: APIActor or UserActor or UnauthenticatedUserActor or 9 more`

      - `APIActor object`

        - `type: optional "api_actor"`

          default: api_actor

        - `api_key_id: string`

        - `ip_address: string`

        - `user_agent: string`

      - `UserActor object`

        - `type: optional "user_actor"`

          default: user_actor

        - `email_address: string`

          format: email

        - `ip_address: string`

        - `user_agent: string`

        - `user_id: string`

      - `UnauthenticatedUserActor object`

        - `type: optional "unauthenticated_user_actor"`

          default: unauthenticated_user_actor

        - `ip_address: string`

        - `user_agent: string`

        - `unauthenticated_email_address: optional string or null`

          format: email

      - `AnthropicActor object`

        - `type: optional "anthropic_actor"`

          default: anthropic_actor

        - `email_address: optional string or null`

          format: email

      - `SystemActor object`

        Automated background processing performed by Anthropic systems, acting
        without a user or customer credential.

        - `type: optional "system_actor"`

          default: system_actor

        - `service: optional string or null`

          Name of the automated process that performed the action, when known.

      - `AgentActor object`

        An agent acting under its own identity rather than a user's.

        - `type: optional "agent_actor"`

          default: agent_actor

        - `agent_id: string`

          The agent's ID, such as "cagt_01HX...".

      - `AdminAPIKeyActor object`

        - `type: optional "admin_api_key_actor"`

          default: admin_api_key_actor

        - `admin_api_key_id: string`

        - `ip_address: string`

        - `user_agent: string`

      - `ServiceAccountActor object`

        - `type: optional "service_account_actor"`

          default: service_account_actor

        - `ip_address: string`

        - `service_account_id: string`

        - `user_agent: string`

      - `ScimDirectorySyncActor object`

        - `type: optional "scim_directory_sync_actor"`

          default: scim_directory_sync_actor

        - `directory_id: string`

        - `workos_event_id: string`

        - `idp_connection_type: optional string or null`

      - `FederatedIdentityActor object`

        A federated external workload authenticated via a verified OIDC token.

        Carries the verified issuer, subject, and audience claims from the
        presented JWT.

        - `type: optional "federated_identity_actor"`

          default: federated_identity_actor

        - `issuer: string`

        - `subject: string`

        - `audience: optional array of string`

        - `ip_address: optional string or null`

        - `user_agent: optional string or null`

      - `FederatedActor object`

        An external identity asserted by a trusted provider — a cloud-provider
        gateway or a customer-registered federation issuer — acting without an
        Anthropic-provisioned account or service account.

        - `type: optional "federated_actor"`

          default: federated_actor

        - `provider: Aws or Azure or Gcp or Oidc`

          - `Aws object`

            Asserting party: the AWS account the organization is bound to.

            - `type: optional "aws"`

              default: aws

            - `account_id: string`

            - `signed_principal: string`

              The AWS-signed ARN of the IAM principal that requested the token.

          - `Azure object`

            Asserting party: the Azure subscription the organization is bound to.

            - `type: optional "azure"`

              default: azure

            - `subscription_id: string`

          - `Gcp object`

            Asserting party: the GCP project the organization is bound to.

            - `type: optional "gcp"`

              default: gcp

            - `project_number: string`

          - `Oidc object`

            Asserting party: a customer-registered OIDC federation issuer.

            - `type: optional "oidc"`

              default: oidc

            - `issuer: optional string or null`

              The federation issuer's URL. Null when the presented credential failed verification.

        - `ip_address: optional string or null`

        - `subject: optional string or null`

          The provider's verified identifier for the caller; its form depends on the provider.

        - `user_agent: optional string or null`

      - `AttestedDeviceActor object`

        An attested mobile device authenticated via Apple App Attest.

        - `type: optional "attested_device_actor"`

          default: attested_device_actor

        - `external_client_id: string`

        - `kid_hash: string`

        - `ip_address: optional string or null`

        - `user_agent: optional string or null`

    - `claude_project_id: string`

      Tagged ID of the project the request targeted, e.g. "claude_proj_01HX...".

    - `id: optional string`

      Unique identifier for the activity e.g. 'activity_abcd1234'

    - `claude_project_document_id: optional string or null`

      Tagged ID of the document the request tried to access, e.g. "claude_proj_doc_01HX...". Absent when the request did not carry a well-formed document identifier.

    - `created_at: optional string`

      When this activity occurred.

      format: date-time

    - `organization_id: optional string or null`

      Organization ID this activity is associated with

    - `organization_uuid: optional string or null`

      Organization UUID where the activity occurred. Null when the activity is not tied to an organization (for example, login and logout events or calls to the Compliance API).

    - `filename: optional string or null`

      **Deprecated**

      No longer populated. Where `claude_project_document_id` is present, resolve the name via the Compliance API project documents endpoint.

  - `ClaudeProjectDocumentBulkDeletionAuditTruncated object`

    A bulk request to delete documents from a Claude project failed with more documents requested than were individually recorded in the audit log.

    - `type: optional "claude_project_document_bulk_deletion_audit_truncated"`

      default: claude_project_document_bulk_deletion_audit_truncated

    - `actor: APIActor or UserActor or UnauthenticatedUserActor or 9 more`

      - `APIActor object`

        - `type: optional "api_actor"`

          default: api_actor

        - `api_key_id: string`

        - `ip_address: string`

        - `user_agent: string`

      - `UserActor object`

        - `type: optional "user_actor"`

          default: user_actor

        - `email_address: string`

          format: email

        - `ip_address: string`

        - `user_agent: string`

        - `user_id: string`

      - `UnauthenticatedUserActor object`

        - `type: optional "unauthenticated_user_actor"`

          default: unauthenticated_user_actor

        - `ip_address: string`

        - `user_agent: string`

        - `unauthenticated_email_address: optional string or null`

          format: email

      - `AnthropicActor object`

        - `type: optional "anthropic_actor"`

          default: anthropic_actor

        - `email_address: optional string or null`

          format: email

      - `SystemActor object`

        Automated background processing performed by Anthropic systems, acting
        without a user or customer credential.

        - `type: optional "system_actor"`

          default: system_actor

        - `service: optional string or null`

          Name of the automated process that performed the action, when known.

      - `AgentActor object`

        An agent acting under its own identity rather than a user's.

        - `type: optional "agent_actor"`

          default: agent_actor

        - `agent_id: string`

          The agent's ID, such as "cagt_01HX...".

      - `AdminAPIKeyActor object`

        - `type: optional "admin_api_key_actor"`

          default: admin_api_key_actor

        - `admin_api_key_id: string`

        - `ip_address: string`

        - `user_agent: string`

      - `ServiceAccountActor object`

        - `type: optional "service_account_actor"`

          default: service_account_actor

        - `ip_address: string`

        - `service_account_id: string`

        - `user_agent: string`

      - `ScimDirectorySyncActor object`

        - `type: optional "scim_directory_sync_actor"`

          default: scim_directory_sync_actor

        - `directory_id: string`

        - `workos_event_id: string`

        - `idp_connection_type: optional string or null`

      - `FederatedIdentityActor object`

        A federated external workload authenticated via a verified OIDC token.

        Carries the verified issuer, subject, and audience claims from the
        presented JWT.

        - `type: optional "federated_identity_actor"`

          default: federated_identity_actor

        - `issuer: string`

        - `subject: string`

        - `audience: optional array of string`

        - `ip_address: optional string or null`

        - `user_agent: optional string or null`

      - `FederatedActor object`

        An external identity asserted by a trusted provider — a cloud-provider
        gateway or a customer-registered federation issuer — acting without an
        Anthropic-provisioned account or service account.

        - `type: optional "federated_actor"`

          default: federated_actor

        - `provider: Aws or Azure or Gcp or Oidc`

          - `Aws object`

            Asserting party: the AWS account the organization is bound to.

            - `type: optional "aws"`

              default: aws

            - `account_id: string`

            - `signed_principal: string`

              The AWS-signed ARN of the IAM principal that requested the token.

          - `Azure object`

            Asserting party: the Azure subscription the organization is bound to.

            - `type: optional "azure"`

              default: azure

            - `subscription_id: string`

          - `Gcp object`

            Asserting party: the GCP project the organization is bound to.

            - `type: optional "gcp"`

              default: gcp

            - `project_number: string`

          - `Oidc object`

            Asserting party: a customer-registered OIDC federation issuer.

            - `type: optional "oidc"`

              default: oidc

            - `issuer: optional string or null`

              The federation issuer's URL. Null when the presented credential failed verification.

        - `ip_address: optional string or null`

        - `subject: optional string or null`

          The provider's verified identifier for the caller; its form depends on the provider.

        - `user_agent: optional string or null`

      - `AttestedDeviceActor object`

        An attested mobile device authenticated via Apple App Attest.

        - `type: optional "attested_device_actor"`

          default: attested_device_actor

        - `external_client_id: string`

        - `kid_hash: string`

        - `ip_address: optional string or null`

        - `user_agent: optional string or null`

    - `audited_count: number`

      Number of documents that received an individual audit record.

    - `claude_project_id: string`

      Tagged ID of the project the bulk deletion targeted, e.g. "claude_proj_01HX...".

    - `requested_count: number`

      Total number of documents the request asked to delete.

    - `id: optional string`

      Unique identifier for the activity e.g. 'activity_abcd1234'

    - `created_at: optional string`

      When this activity occurred.

      format: date-time

    - `organization_id: optional string or null`

      Organization ID this activity is associated with

    - `organization_uuid: optional string or null`

      Organization UUID where the activity occurred. Null when the activity is not tied to an organization (for example, login and logout events or calls to the Compliance API).

  - `ClaudeProjectDocumentDeleted object`

    A document was deleted from a Claude project.

    - `type: optional "claude_project_document_deleted"`

      default: claude_project_document_deleted

    - `actor: APIActor or UserActor or UnauthenticatedUserActor or 9 more`

      - `APIActor object`

        - `type: optional "api_actor"`

          default: api_actor

        - `api_key_id: string`

        - `ip_address: string`

        - `user_agent: string`

      - `UserActor object`

        - `type: optional "user_actor"`

          default: user_actor

        - `email_address: string`

          format: email

        - `ip_address: string`

        - `user_agent: string`

        - `user_id: string`

      - `UnauthenticatedUserActor object`

        - `type: optional "unauthenticated_user_actor"`

          default: unauthenticated_user_actor

        - `ip_address: string`

        - `user_agent: string`

        - `unauthenticated_email_address: optional string or null`

          format: email

      - `AnthropicActor object`

        - `type: optional "anthropic_actor"`

          default: anthropic_actor

        - `email_address: optional string or null`

          format: email

      - `SystemActor object`

        Automated background processing performed by Anthropic systems, acting
        without a user or customer credential.

        - `type: optional "system_actor"`

          default: system_actor

        - `service: optional string or null`

          Name of the automated process that performed the action, when known.

      - `AgentActor object`

        An agent acting under its own identity rather than a user's.

        - `type: optional "agent_actor"`

          default: agent_actor

        - `agent_id: string`

          The agent's ID, such as "cagt_01HX...".

      - `AdminAPIKeyActor object`

        - `type: optional "admin_api_key_actor"`

          default: admin_api_key_actor

        - `admin_api_key_id: string`

        - `ip_address: string`

        - `user_agent: string`

      - `ServiceAccountActor object`

        - `type: optional "service_account_actor"`

          default: service_account_actor

        - `ip_address: string`

        - `service_account_id: string`

        - `user_agent: string`

      - `ScimDirectorySyncActor object`

        - `type: optional "scim_directory_sync_actor"`

          default: scim_directory_sync_actor

        - `directory_id: string`

        - `workos_event_id: string`

        - `idp_connection_type: optional string or null`

      - `FederatedIdentityActor object`

        A federated external workload authenticated via a verified OIDC token.

        Carries the verified issuer, subject, and audience claims from the
        presented JWT.

        - `type: optional "federated_identity_actor"`

          default: federated_identity_actor

        - `issuer: string`

        - `subject: string`

        - `audience: optional array of string`

        - `ip_address: optional string or null`

        - `user_agent: optional string or null`

      - `FederatedActor object`

        An external identity asserted by a trusted provider — a cloud-provider
        gateway or a customer-registered federation issuer — acting without an
        Anthropic-provisioned account or service account.

        - `type: optional "federated_actor"`

          default: federated_actor

        - `provider: Aws or Azure or Gcp or Oidc`

          - `Aws object`

            Asserting party: the AWS account the organization is bound to.

            - `type: optional "aws"`

              default: aws

            - `account_id: string`

            - `signed_principal: string`

              The AWS-signed ARN of the IAM principal that requested the token.

          - `Azure object`

            Asserting party: the Azure subscription the organization is bound to.

            - `type: optional "azure"`

              default: azure

            - `subscription_id: string`

          - `Gcp object`

            Asserting party: the GCP project the organization is bound to.

            - `type: optional "gcp"`

              default: gcp

            - `project_number: string`

          - `Oidc object`

            Asserting party: a customer-registered OIDC federation issuer.

            - `type: optional "oidc"`

              default: oidc

            - `issuer: optional string or null`

              The federation issuer's URL. Null when the presented credential failed verification.

        - `ip_address: optional string or null`

        - `subject: optional string or null`

          The provider's verified identifier for the caller; its form depends on the provider.

        - `user_agent: optional string or null`

      - `AttestedDeviceActor object`

        An attested mobile device authenticated via Apple App Attest.

        - `type: optional "attested_device_actor"`

          default: attested_device_actor

        - `external_client_id: string`

        - `kid_hash: string`

        - `ip_address: optional string or null`

        - `user_agent: optional string or null`

    - `claude_project_document_id: string`

      Tagged ID of the document that was deleted, e.g. "claude_proj_doc_01HX...".

    - `claude_project_id: string`

      Tagged ID of the project the document was deleted from, e.g. "claude_proj_01HX...".

    - `id: optional string`

      Unique identifier for the activity e.g. 'activity_abcd1234'

    - `created_at: optional string`

      When this activity occurred.

      format: date-time

    - `organization_id: optional string or null`

      Organization ID this activity is associated with

    - `organization_uuid: optional string or null`

      Organization UUID where the activity occurred. Null when the activity is not tied to an organization (for example, login and logout events or calls to the Compliance API).

    - `filename: optional string or null`

      **Deprecated**

      No longer populated. The name can't be looked up once the document is deleted.

  - `ClaudeProjectDocumentDeletionFailed object`

    A request to delete a document from a Claude project failed.

    - `type: optional "claude_project_document_deletion_failed"`

      default: claude_project_document_deletion_failed

    - `actor: APIActor or UserActor or UnauthenticatedUserActor or 9 more`

      - `APIActor object`

        - `type: optional "api_actor"`

          default: api_actor

        - `api_key_id: string`

        - `ip_address: string`

        - `user_agent: string`

      - `UserActor object`

        - `type: optional "user_actor"`

          default: user_actor

        - `email_address: string`

          format: email

        - `ip_address: string`

        - `user_agent: string`

        - `user_id: string`

      - `UnauthenticatedUserActor object`

        - `type: optional "unauthenticated_user_actor"`

          default: unauthenticated_user_actor

        - `ip_address: string`

        - `user_agent: string`

        - `unauthenticated_email_address: optional string or null`

          format: email

      - `AnthropicActor object`

        - `type: optional "anthropic_actor"`

          default: anthropic_actor

        - `email_address: optional string or null`

          format: email

      - `SystemActor object`

        Automated background processing performed by Anthropic systems, acting
        without a user or customer credential.

        - `type: optional "system_actor"`

          default: system_actor

        - `service: optional string or null`

          Name of the automated process that performed the action, when known.

      - `AgentActor object`

        An agent acting under its own identity rather than a user's.

        - `type: optional "agent_actor"`

          default: agent_actor

        - `agent_id: string`

          The agent's ID, such as "cagt_01HX...".

      - `AdminAPIKeyActor object`

        - `type: optional "admin_api_key_actor"`

          default: admin_api_key_actor

        - `admin_api_key_id: string`

        - `ip_address: string`

        - `user_agent: string`

      - `ServiceAccountActor object`

        - `type: optional "service_account_actor"`

          default: service_account_actor

        - `ip_address: string`

        - `service_account_id: string`

        - `user_agent: string`

      - `ScimDirectorySyncActor object`

        - `type: optional "scim_directory_sync_actor"`

          default: scim_directory_sync_actor

        - `directory_id: string`

        - `workos_event_id: string`

        - `idp_connection_type: optional string or null`

      - `FederatedIdentityActor object`

        A federated external workload authenticated via a verified OIDC token.

        Carries the verified issuer, subject, and audience claims from the
        presented JWT.

        - `type: optional "federated_identity_actor"`

          default: federated_identity_actor

        - `issuer: string`

        - `subject: string`

        - `audience: optional array of string`

        - `ip_address: optional string or null`

        - `user_agent: optional string or null`

      - `FederatedActor object`

        An external identity asserted by a trusted provider — a cloud-provider
        gateway or a customer-registered federation issuer — acting without an
        Anthropic-provisioned account or service account.

        - `type: optional "federated_actor"`

          default: federated_actor

        - `provider: Aws or Azure or Gcp or Oidc`

          - `Aws object`

            Asserting party: the AWS account the organization is bound to.

            - `type: optional "aws"`

              default: aws

            - `account_id: string`

            - `signed_principal: string`

              The AWS-signed ARN of the IAM principal that requested the token.

          - `Azure object`

            Asserting party: the Azure subscription the organization is bound to.

            - `type: optional "azure"`

              default: azure

            - `subscription_id: string`

          - `Gcp object`

            Asserting party: the GCP project the organization is bound to.

            - `type: optional "gcp"`

              default: gcp

            - `project_number: string`

          - `Oidc object`

            Asserting party: a customer-registered OIDC federation issuer.

            - `type: optional "oidc"`

              default: oidc

            - `issuer: optional string or null`

              The federation issuer's URL. Null when the presented credential failed verification.

        - `ip_address: optional string or null`

        - `subject: optional string or null`

          The provider's verified identifier for the caller; its form depends on the provider.

        - `user_agent: optional string or null`

      - `AttestedDeviceActor object`

        An attested mobile device authenticated via Apple App Attest.

        - `type: optional "attested_device_actor"`

          default: attested_device_actor

        - `external_client_id: string`

        - `kid_hash: string`

        - `ip_address: optional string or null`

        - `user_agent: optional string or null`

    - `claude_project_id: string`

      Tagged ID of the project the deletion targeted, e.g. "claude_proj_01HX...".

    - `id: optional string`

      Unique identifier for the activity e.g. 'activity_abcd1234'

    - `claude_project_document_id: optional string or null`

      Tagged ID of the document the deletion targeted, e.g. "claude_proj_doc_01HX...".

    - `created_at: optional string`

      When this activity occurred.

      format: date-time

    - `filename: optional string or null`

      Name of the document, when known.

    - `organization_id: optional string or null`

      Organization ID this activity is associated with

    - `organization_uuid: optional string or null`

      Organization UUID where the activity occurred. Null when the activity is not tied to an organization (for example, login and logout events or calls to the Compliance API).

  - `ClaudeProjectDocumentUpdated object`

    The content of a document in a Claude project was replaced in place.

    - `type: optional "claude_project_document_updated"`

      default: claude_project_document_updated

    - `actor: APIActor or UserActor or UnauthenticatedUserActor or 9 more`

      - `APIActor object`

        - `type: optional "api_actor"`

          default: api_actor

        - `api_key_id: string`

        - `ip_address: string`

        - `user_agent: string`

      - `UserActor object`

        - `type: optional "user_actor"`

          default: user_actor

        - `email_address: string`

          format: email

        - `ip_address: string`

        - `user_agent: string`

        - `user_id: string`

      - `UnauthenticatedUserActor object`

        - `type: optional "unauthenticated_user_actor"`

          default: unauthenticated_user_actor

        - `ip_address: string`

        - `user_agent: string`

        - `unauthenticated_email_address: optional string or null`

          format: email

      - `AnthropicActor object`

        - `type: optional "anthropic_actor"`

          default: anthropic_actor

        - `email_address: optional string or null`

          format: email

      - `SystemActor object`

        Automated background processing performed by Anthropic systems, acting
        without a user or customer credential.

        - `type: optional "system_actor"`

          default: system_actor

        - `service: optional string or null`

          Name of the automated process that performed the action, when known.

      - `AgentActor object`

        An agent acting under its own identity rather than a user's.

        - `type: optional "agent_actor"`

          default: agent_actor

        - `agent_id: string`

          The agent's ID, such as "cagt_01HX...".

      - `AdminAPIKeyActor object`

        - `type: optional "admin_api_key_actor"`

          default: admin_api_key_actor

        - `admin_api_key_id: string`

        - `ip_address: string`

        - `user_agent: string`

      - `ServiceAccountActor object`

        - `type: optional "service_account_actor"`

          default: service_account_actor

        - `ip_address: string`

        - `service_account_id: string`

        - `user_agent: string`

      - `ScimDirectorySyncActor object`

        - `type: optional "scim_directory_sync_actor"`

          default: scim_directory_sync_actor

        - `directory_id: string`

        - `workos_event_id: string`

        - `idp_connection_type: optional string or null`

      - `FederatedIdentityActor object`

        A federated external workload authenticated via a verified OIDC token.

        Carries the verified issuer, subject, and audience claims from the
        presented JWT.

        - `type: optional "federated_identity_actor"`

          default: federated_identity_actor

        - `issuer: string`

        - `subject: string`

        - `audience: optional array of string`

        - `ip_address: optional string or null`

        - `user_agent: optional string or null`

      - `FederatedActor object`

        An external identity asserted by a trusted provider — a cloud-provider
        gateway or a customer-registered federation issuer — acting without an
        Anthropic-provisioned account or service account.

        - `type: optional "federated_actor"`

          default: federated_actor

        - `provider: Aws or Azure or Gcp or Oidc`

          - `Aws object`

            Asserting party: the AWS account the organization is bound to.

            - `type: optional "aws"`

              default: aws

            - `account_id: string`

            - `signed_principal: string`

              The AWS-signed ARN of the IAM principal that requested the token.

          - `Azure object`

            Asserting party: the Azure subscription the organization is bound to.

            - `type: optional "azure"`

              default: azure

            - `subscription_id: string`

          - `Gcp object`

            Asserting party: the GCP project the organization is bound to.

            - `type: optional "gcp"`

              default: gcp

            - `project_number: string`

          - `Oidc object`

            Asserting party: a customer-registered OIDC federation issuer.

            - `type: optional "oidc"`

              default: oidc

            - `issuer: optional string or null`

              The federation issuer's URL. Null when the presented credential failed verification.

        - `ip_address: optional string or null`

        - `subject: optional string or null`

          The provider's verified identifier for the caller; its form depends on the provider.

        - `user_agent: optional string or null`

      - `AttestedDeviceActor object`

        An attested mobile device authenticated via Apple App Attest.

        - `type: optional "attested_device_actor"`

          default: attested_device_actor

        - `external_client_id: string`

        - `kid_hash: string`

        - `ip_address: optional string or null`

        - `user_agent: optional string or null`

    - `claude_project_document_id: string`

      Tagged ID of the document whose content was replaced, e.g. "claude_proj_doc_01HX...".

    - `claude_project_id: string`

      Tagged ID of the project containing the document, e.g. "claude_proj_01HX...".

    - `id: optional string`

      Unique identifier for the activity e.g. 'activity_abcd1234'

    - `created_at: optional string`

      When this activity occurred.

      format: date-time

    - `inference_hooks_not_checked_reason: optional "circuit_breaker_tripped" or "failed_open" or "unspecified" or null`

      Why the new content was stored with no verdict from the Inference hooks endpoint. Absent when the content was checked. Absence does not prove that a check ran. The field is also absent in shadow mode, when the Inference hooks rollout percentage left the content out, where no check applies to this upload, and on records from before this field existed.

      - `"circuit_breaker_tripped"`

      - `"failed_open"`

      - `"unspecified"`

    - `organization_id: optional string or null`

      Organization ID this activity is associated with

    - `organization_uuid: optional string or null`

      Organization UUID where the activity occurred. Null when the activity is not tied to an organization (for example, login and logout events or calls to the Compliance API).

    - `filename: optional string or null`

      **Deprecated**

      No longer populated: the feed carries the object id; resolve the name via the Compliance API.

  - `ClaudeProjectDocumentUploaded object`

    A document was uploaded to a Claude project.

    - `type: optional "claude_project_document_uploaded"`

      default: claude_project_document_uploaded

    - `actor: APIActor or UserActor or UnauthenticatedUserActor or 9 more`

      - `APIActor object`

        - `type: optional "api_actor"`

          default: api_actor

        - `api_key_id: string`

        - `ip_address: string`

        - `user_agent: string`

      - `UserActor object`

        - `type: optional "user_actor"`

          default: user_actor

        - `email_address: string`

          format: email

        - `ip_address: string`

        - `user_agent: string`

        - `user_id: string`

      - `UnauthenticatedUserActor object`

        - `type: optional "unauthenticated_user_actor"`

          default: unauthenticated_user_actor

        - `ip_address: string`

        - `user_agent: string`

        - `unauthenticated_email_address: optional string or null`

          format: email

      - `AnthropicActor object`

        - `type: optional "anthropic_actor"`

          default: anthropic_actor

        - `email_address: optional string or null`

          format: email

      - `SystemActor object`

        Automated background processing performed by Anthropic systems, acting
        without a user or customer credential.

        - `type: optional "system_actor"`

          default: system_actor

        - `service: optional string or null`

          Name of the automated process that performed the action, when known.

      - `AgentActor object`

        An agent acting under its own identity rather than a user's.

        - `type: optional "agent_actor"`

          default: agent_actor

        - `agent_id: string`

          The agent's ID, such as "cagt_01HX...".

      - `AdminAPIKeyActor object`

        - `type: optional "admin_api_key_actor"`

          default: admin_api_key_actor

        - `admin_api_key_id: string`

        - `ip_address: string`

        - `user_agent: string`

      - `ServiceAccountActor object`

        - `type: optional "service_account_actor"`

          default: service_account_actor

        - `ip_address: string`

        - `service_account_id: string`

        - `user_agent: string`

      - `ScimDirectorySyncActor object`

        - `type: optional "scim_directory_sync_actor"`

          default: scim_directory_sync_actor

        - `directory_id: string`

        - `workos_event_id: string`

        - `idp_connection_type: optional string or null`

      - `FederatedIdentityActor object`

        A federated external workload authenticated via a verified OIDC token.

        Carries the verified issuer, subject, and audience claims from the
        presented JWT.

        - `type: optional "federated_identity_actor"`

          default: federated_identity_actor

        - `issuer: string`

        - `subject: string`

        - `audience: optional array of string`

        - `ip_address: optional string or null`

        - `user_agent: optional string or null`

      - `FederatedActor object`

        An external identity asserted by a trusted provider — a cloud-provider
        gateway or a customer-registered federation issuer — acting without an
        Anthropic-provisioned account or service account.

        - `type: optional "federated_actor"`

          default: federated_actor

        - `provider: Aws or Azure or Gcp or Oidc`

          - `Aws object`

            Asserting party: the AWS account the organization is bound to.

            - `type: optional "aws"`

              default: aws

            - `account_id: string`

            - `signed_principal: string`

              The AWS-signed ARN of the IAM principal that requested the token.

          - `Azure object`

            Asserting party: the Azure subscription the organization is bound to.

            - `type: optional "azure"`

              default: azure

            - `subscription_id: string`

          - `Gcp object`

            Asserting party: the GCP project the organization is bound to.

            - `type: optional "gcp"`

              default: gcp

            - `project_number: string`

          - `Oidc object`

            Asserting party: a customer-registered OIDC federation issuer.

            - `type: optional "oidc"`

              default: oidc

            - `issuer: optional string or null`

              The federation issuer's URL. Null when the presented credential failed verification.

        - `ip_address: optional string or null`

        - `subject: optional string or null`

          The provider's verified identifier for the caller; its form depends on the provider.

        - `user_agent: optional string or null`

      - `AttestedDeviceActor object`

        An attested mobile device authenticated via Apple App Attest.

        - `type: optional "attested_device_actor"`

          default: attested_device_actor

        - `external_client_id: string`

        - `kid_hash: string`

        - `ip_address: optional string or null`

        - `user_agent: optional string or null`

    - `claude_project_document_id: string`

      Tagged ID of the document that was uploaded, e.g. "claude_proj_doc_01HX...".

    - `claude_project_id: string`

      Tagged ID of the project the document was uploaded to, e.g. "claude_proj_01HX...".

    - `id: optional string`

      Unique identifier for the activity e.g. 'activity_abcd1234'

    - `created_at: optional string`

      When this activity occurred.

      format: date-time

    - `inference_hooks_not_checked_reason: optional "circuit_breaker_tripped" or "failed_open" or "unspecified" or null`

      Why this document was stored with no verdict from the Inference hooks endpoint. Absent when the document was checked. Absence does not prove that a check ran. The field is also absent in shadow mode, when the Inference hooks rollout percentage left the document out, where no check applies to this upload, and on records from before this field existed.

      - `"circuit_breaker_tripped"`

      - `"failed_open"`

      - `"unspecified"`

    - `organization_id: optional string or null`

      Organization ID this activity is associated with

    - `organization_uuid: optional string or null`

      Organization UUID where the activity occurred. Null when the activity is not tied to an organization (for example, login and logout events or calls to the Compliance API).

    - `purview_sensitivity_labels: optional Found or NotApplicable or Unreadable or NotChecked or null`

      The Microsoft Purview sensitivity labels of the file that the document's text was extracted from. Null or absent when no answer was recorded, for example because Anthropic had not enabled this field for the organization, or because the document was saved from text alone, without its file. An absent value does not show that the field was off. Only `found` with an empty `labels` means that no label was found in the file. `found` alone does not mean that there was one, so a rule that looks for labeled files must test the entries of `labels` and not only `type`. Treat a `type` that you do not recognize as an answer that is not known. The values come from unsigned text inside the file, so they are a signal to alert on and not proof of how the file is classified. They are not encrypted with the organization's customer-managed key, if it has one.

      - `Found object`

        The file's labels were read. If `labels` is empty, every place where a file of this type can store a label was read, and the file has no label other than ones marked disabled or removed.

        - `type: optional "found"`

          default: found

        - `labels: optional array of object`

          The labels that the file applies, in no particular order: at most 16, and no two with the same `label_id` and `entra_tenant_id`. If there is at least one, others may exist, because part of the file could not be read, the file names more than 16, or an ID in it is not a GUID.

          - `label_id: string`

            ID of the label in Microsoft Purview, a lowercase GUID.

          - `entra_tenant_id: optional string or null`

            Directory (tenant) ID of the Microsoft Entra tenant that the label belongs to, a lowercase GUID. Null or absent when the file does not name exactly one tenant for the label, or names something that is not a GUID.

          - `has_protection: optional boolean or null`

            Whether the file says that the label encrypts it. Null or absent when the file does not say.

          - `label_name: optional string or null`

            The name that the file gives the label, at most 256 characters. Returned only in file metadata and on the files of chat messages, not in the Activity Feed. It can differ from the label's display name in Microsoft Purview, so use `label_id` to look that up. Null or absent when no name was recorded, for example because the file stores no usable name or was uploaded before Anthropic began recording names.

          - `set_at: optional string or null`

            When the file says the label was applied, in UTC and whole seconds. Null or absent when it gives no time that can be read.

            format: date-time

      - `NotApplicable object`

        Labels are not read from files of this type, whether or not such a file could hold one.

        - `type: optional "not_applicable"`

          default: not_applicable

      - `Unreadable object`

        No label could be read because of the file itself, for example because it is damaged or in an older Office format such as .doc.

        - `type: optional "unreadable"`

          default: unreadable

      - `NotChecked object`

        The read was not made or not completed for a reason that has nothing to do with the file's content, such as a timeout.

        - `type: optional "not_checked"`

          default: not_checked

    - `filename: optional string or null`

      **Deprecated**

      No longer populated: the feed carries the object id; resolve the name via the Compliance API.

  - `ClaudeProjectDocumentViewed object`

    A document in a Claude project was viewed.

    - `type: optional "claude_project_document_viewed"`

      default: claude_project_document_viewed

    - `actor: APIActor or UserActor or UnauthenticatedUserActor or 9 more`

      - `APIActor object`

        - `type: optional "api_actor"`

          default: api_actor

        - `api_key_id: string`

        - `ip_address: string`

        - `user_agent: string`

      - `UserActor object`

        - `type: optional "user_actor"`

          default: user_actor

        - `email_address: string`

          format: email

        - `ip_address: string`

        - `user_agent: string`

        - `user_id: string`

      - `UnauthenticatedUserActor object`

        - `type: optional "unauthenticated_user_actor"`

          default: unauthenticated_user_actor

        - `ip_address: string`

        - `user_agent: string`

        - `unauthenticated_email_address: optional string or null`

          format: email

      - `AnthropicActor object`

        - `type: optional "anthropic_actor"`

          default: anthropic_actor

        - `email_address: optional string or null`

          format: email

      - `SystemActor object`

        Automated background processing performed by Anthropic systems, acting
        without a user or customer credential.

        - `type: optional "system_actor"`

          default: system_actor

        - `service: optional string or null`

          Name of the automated process that performed the action, when known.

      - `AgentActor object`

        An agent acting under its own identity rather than a user's.

        - `type: optional "agent_actor"`

          default: agent_actor

        - `agent_id: string`

          The agent's ID, such as "cagt_01HX...".

      - `AdminAPIKeyActor object`

        - `type: optional "admin_api_key_actor"`

          default: admin_api_key_actor

        - `admin_api_key_id: string`

        - `ip_address: string`

        - `user_agent: string`

      - `ServiceAccountActor object`

        - `type: optional "service_account_actor"`

          default: service_account_actor

        - `ip_address: string`

        - `service_account_id: string`

        - `user_agent: string`

      - `ScimDirectorySyncActor object`

        - `type: optional "scim_directory_sync_actor"`

          default: scim_directory_sync_actor

        - `directory_id: string`

        - `workos_event_id: string`

        - `idp_connection_type: optional string or null`

      - `FederatedIdentityActor object`

        A federated external workload authenticated via a verified OIDC token.

        Carries the verified issuer, subject, and audience claims from the
        presented JWT.

        - `type: optional "federated_identity_actor"`

          default: federated_identity_actor

        - `issuer: string`

        - `subject: string`

        - `audience: optional array of string`

        - `ip_address: optional string or null`

        - `user_agent: optional string or null`

      - `FederatedActor object`

        An external identity asserted by a trusted provider — a cloud-provider
        gateway or a customer-registered federation issuer — acting without an
        Anthropic-provisioned account or service account.

        - `type: optional "federated_actor"`

          default: federated_actor

        - `provider: Aws or Azure or Gcp or Oidc`

          - `Aws object`

            Asserting party: the AWS account the organization is bound to.

            - `type: optional "aws"`

              default: aws

            - `account_id: string`

            - `signed_principal: string`

              The AWS-signed ARN of the IAM principal that requested the token.

          - `Azure object`

            Asserting party: the Azure subscription the organization is bound to.

            - `type: optional "azure"`

              default: azure

            - `subscription_id: string`

          - `Gcp object`

            Asserting party: the GCP project the organization is bound to.

            - `type: optional "gcp"`

              default: gcp

            - `project_number: string`

          - `Oidc object`

            Asserting party: a customer-registered OIDC federation issuer.

            - `type: optional "oidc"`

              default: oidc

            - `issuer: optional string or null`

              The federation issuer's URL. Null when the presented credential failed verification.

        - `ip_address: optional string or null`

        - `subject: optional string or null`

          The provider's verified identifier for the caller; its form depends on the provider.

        - `user_agent: optional string or null`

      - `AttestedDeviceActor object`

        An attested mobile device authenticated via Apple App Attest.

        - `type: optional "attested_device_actor"`

          default: attested_device_actor

        - `external_client_id: string`

        - `kid_hash: string`

        - `ip_address: optional string or null`

        - `user_agent: optional string or null`

    - `claude_project_document_id: string`

      Tagged ID of the document that was viewed, e.g. "claude_proj_doc_01HX...".

    - `claude_project_id: string`

      Tagged ID of the project containing the document, e.g. "claude_proj_01HX...".

    - `id: optional string`

      Unique identifier for the activity e.g. 'activity_abcd1234'

    - `created_at: optional string`

      When this activity occurred.

      format: date-time

    - `organization_id: optional string or null`

      Organization ID this activity is associated with

    - `organization_uuid: optional string or null`

      Organization UUID where the activity occurred. Null when the activity is not tied to an organization (for example, login and logout events or calls to the Compliance API).

    - `filename: optional string or null`

      **Deprecated**

      No longer populated: the feed carries the object id; resolve the name via the Compliance API.

  - `ClaudeProjectFileAccessFailed object`

    An attempt to access a file in a Claude project failed.

    - `type: optional "claude_project_file_access_failed"`

      default: claude_project_file_access_failed

    - `actor: APIActor or UserActor or UnauthenticatedUserActor or 9 more`

      - `APIActor object`

        - `type: optional "api_actor"`

          default: api_actor

        - `api_key_id: string`

        - `ip_address: string`

        - `user_agent: string`

      - `UserActor object`

        - `type: optional "user_actor"`

          default: user_actor

        - `email_address: string`

          format: email

        - `ip_address: string`

        - `user_agent: string`

        - `user_id: string`

      - `UnauthenticatedUserActor object`

        - `type: optional "unauthenticated_user_actor"`

          default: unauthenticated_user_actor

        - `ip_address: string`

        - `user_agent: string`

        - `unauthenticated_email_address: optional string or null`

          format: email

      - `AnthropicActor object`

        - `type: optional "anthropic_actor"`

          default: anthropic_actor

        - `email_address: optional string or null`

          format: email

      - `SystemActor object`

        Automated background processing performed by Anthropic systems, acting
        without a user or customer credential.

        - `type: optional "system_actor"`

          default: system_actor

        - `service: optional string or null`

          Name of the automated process that performed the action, when known.

      - `AgentActor object`

        An agent acting under its own identity rather than a user's.

        - `type: optional "agent_actor"`

          default: agent_actor

        - `agent_id: string`

          The agent's ID, such as "cagt_01HX...".

      - `AdminAPIKeyActor object`

        - `type: optional "admin_api_key_actor"`

          default: admin_api_key_actor

        - `admin_api_key_id: string`

        - `ip_address: string`

        - `user_agent: string`

      - `ServiceAccountActor object`

        - `type: optional "service_account_actor"`

          default: service_account_actor

        - `ip_address: string`

        - `service_account_id: string`

        - `user_agent: string`

      - `ScimDirectorySyncActor object`

        - `type: optional "scim_directory_sync_actor"`

          default: scim_directory_sync_actor

        - `directory_id: string`

        - `workos_event_id: string`

        - `idp_connection_type: optional string or null`

      - `FederatedIdentityActor object`

        A federated external workload authenticated via a verified OIDC token.

        Carries the verified issuer, subject, and audience claims from the
        presented JWT.

        - `type: optional "federated_identity_actor"`

          default: federated_identity_actor

        - `issuer: string`

        - `subject: string`

        - `audience: optional array of string`

        - `ip_address: optional string or null`

        - `user_agent: optional string or null`

      - `FederatedActor object`

        An external identity asserted by a trusted provider — a cloud-provider
        gateway or a customer-registered federation issuer — acting without an
        Anthropic-provisioned account or service account.

        - `type: optional "federated_actor"`

          default: federated_actor

        - `provider: Aws or Azure or Gcp or Oidc`

          - `Aws object`

            Asserting party: the AWS account the organization is bound to.

            - `type: optional "aws"`

              default: aws

            - `account_id: string`

            - `signed_principal: string`

              The AWS-signed ARN of the IAM principal that requested the token.

          - `Azure object`

            Asserting party: the Azure subscription the organization is bound to.

            - `type: optional "azure"`

              default: azure

            - `subscription_id: string`

          - `Gcp object`

            Asserting party: the GCP project the organization is bound to.

            - `type: optional "gcp"`

              default: gcp

            - `project_number: string`

          - `Oidc object`

            Asserting party: a customer-registered OIDC federation issuer.

            - `type: optional "oidc"`

              default: oidc

            - `issuer: optional string or null`

              The federation issuer's URL. Null when the presented credential failed verification.

        - `ip_address: optional string or null`

        - `subject: optional string or null`

          The provider's verified identifier for the caller; its form depends on the provider.

        - `user_agent: optional string or null`

      - `AttestedDeviceActor object`

        An attested mobile device authenticated via Apple App Attest.

        - `type: optional "attested_device_actor"`

          default: attested_device_actor

        - `external_client_id: string`

        - `kid_hash: string`

        - `ip_address: optional string or null`

        - `user_agent: optional string or null`

    - `claude_file_id: string`

      Tagged ID of the file the request tried to access, e.g. "claude_file_01HX...".

    - `claude_project_id: string`

      Tagged ID of the project the request targeted, e.g. "claude_proj_01HX...".

    - `id: optional string`

      Unique identifier for the activity e.g. 'activity_abcd1234'

    - `created_at: optional string`

      When this activity occurred.

      format: date-time

    - `organization_id: optional string or null`

      Organization ID this activity is associated with

    - `organization_uuid: optional string or null`

      Organization UUID where the activity occurred. Null when the activity is not tied to an organization (for example, login and logout events or calls to the Compliance API).

  - `ClaudeProjectFileBulkDeletionAuditTruncated object`

    A bulk request to delete files from a Claude project failed with more files requested than were individually recorded in the audit log.

    - `type: optional "claude_project_file_bulk_deletion_audit_truncated"`

      default: claude_project_file_bulk_deletion_audit_truncated

    - `actor: APIActor or UserActor or UnauthenticatedUserActor or 9 more`

      - `APIActor object`

        - `type: optional "api_actor"`

          default: api_actor

        - `api_key_id: string`

        - `ip_address: string`

        - `user_agent: string`

      - `UserActor object`

        - `type: optional "user_actor"`

          default: user_actor

        - `email_address: string`

          format: email

        - `ip_address: string`

        - `user_agent: string`

        - `user_id: string`

      - `UnauthenticatedUserActor object`

        - `type: optional "unauthenticated_user_actor"`

          default: unauthenticated_user_actor

        - `ip_address: string`

        - `user_agent: string`

        - `unauthenticated_email_address: optional string or null`

          format: email

      - `AnthropicActor object`

        - `type: optional "anthropic_actor"`

          default: anthropic_actor

        - `email_address: optional string or null`

          format: email

      - `SystemActor object`

        Automated background processing performed by Anthropic systems, acting
        without a user or customer credential.

        - `type: optional "system_actor"`

          default: system_actor

        - `service: optional string or null`

          Name of the automated process that performed the action, when known.

      - `AgentActor object`

        An agent acting under its own identity rather than a user's.

        - `type: optional "agent_actor"`

          default: agent_actor

        - `agent_id: string`

          The agent's ID, such as "cagt_01HX...".

      - `AdminAPIKeyActor object`

        - `type: optional "admin_api_key_actor"`

          default: admin_api_key_actor

        - `admin_api_key_id: string`

        - `ip_address: string`

        - `user_agent: string`

      - `ServiceAccountActor object`

        - `type: optional "service_account_actor"`

          default: service_account_actor

        - `ip_address: string`

        - `service_account_id: string`

        - `user_agent: string`

      - `ScimDirectorySyncActor object`

        - `type: optional "scim_directory_sync_actor"`

          default: scim_directory_sync_actor

        - `directory_id: string`

        - `workos_event_id: string`

        - `idp_connection_type: optional string or null`

      - `FederatedIdentityActor object`

        A federated external workload authenticated via a verified OIDC token.

        Carries the verified issuer, subject, and audience claims from the
        presented JWT.

        - `type: optional "federated_identity_actor"`

          default: federated_identity_actor

        - `issuer: string`

        - `subject: string`

        - `audience: optional array of string`

        - `ip_address: optional string or null`

        - `user_agent: optional string or null`

      - `FederatedActor object`

        An external identity asserted by a trusted provider — a cloud-provider
        gateway or a customer-registered federation issuer — acting without an
        Anthropic-provisioned account or service account.

        - `type: optional "federated_actor"`

          default: federated_actor

        - `provider: Aws or Azure or Gcp or Oidc`

          - `Aws object`

            Asserting party: the AWS account the organization is bound to.

            - `type: optional "aws"`

              default: aws

            - `account_id: string`

            - `signed_principal: string`

              The AWS-signed ARN of the IAM principal that requested the token.

          - `Azure object`

            Asserting party: the Azure subscription the organization is bound to.

            - `type: optional "azure"`

              default: azure

            - `subscription_id: string`

          - `Gcp object`

            Asserting party: the GCP project the organization is bound to.

            - `type: optional "gcp"`

              default: gcp

            - `project_number: string`

          - `Oidc object`

            Asserting party: a customer-registered OIDC federation issuer.

            - `type: optional "oidc"`

              default: oidc

            - `issuer: optional string or null`

              The federation issuer's URL. Null when the presented credential failed verification.

        - `ip_address: optional string or null`

        - `subject: optional string or null`

          The provider's verified identifier for the caller; its form depends on the provider.

        - `user_agent: optional string or null`

      - `AttestedDeviceActor object`

        An attested mobile device authenticated via Apple App Attest.

        - `type: optional "attested_device_actor"`

          default: attested_device_actor

        - `external_client_id: string`

        - `kid_hash: string`

        - `ip_address: optional string or null`

        - `user_agent: optional string or null`

    - `audited_count: number`

      Number of files that received an individual audit record.

    - `claude_project_id: string`

      Tagged ID of the project the bulk deletion targeted, e.g. "claude_proj_01HX...".

    - `requested_count: number`

      Total number of files the request asked to delete.

    - `id: optional string`

      Unique identifier for the activity e.g. 'activity_abcd1234'

    - `created_at: optional string`

      When this activity occurred.

      format: date-time

    - `organization_id: optional string or null`

      Organization ID this activity is associated with

    - `organization_uuid: optional string or null`

      Organization UUID where the activity occurred. Null when the activity is not tied to an organization (for example, login and logout events or calls to the Compliance API).

  - `ClaudeProjectFileDeleted object`

    A file was deleted from a Claude project.

    - `type: optional "claude_project_file_deleted"`

      default: claude_project_file_deleted

    - `actor: APIActor or UserActor or UnauthenticatedUserActor or 9 more`

      - `APIActor object`

        - `type: optional "api_actor"`

          default: api_actor

        - `api_key_id: string`

        - `ip_address: string`

        - `user_agent: string`

      - `UserActor object`

        - `type: optional "user_actor"`

          default: user_actor

        - `email_address: string`

          format: email

        - `ip_address: string`

        - `user_agent: string`

        - `user_id: string`

      - `UnauthenticatedUserActor object`

        - `type: optional "unauthenticated_user_actor"`

          default: unauthenticated_user_actor

        - `ip_address: string`

        - `user_agent: string`

        - `unauthenticated_email_address: optional string or null`

          format: email

      - `AnthropicActor object`

        - `type: optional "anthropic_actor"`

          default: anthropic_actor

        - `email_address: optional string or null`

          format: email

      - `SystemActor object`

        Automated background processing performed by Anthropic systems, acting
        without a user or customer credential.

        - `type: optional "system_actor"`

          default: system_actor

        - `service: optional string or null`

          Name of the automated process that performed the action, when known.

      - `AgentActor object`

        An agent acting under its own identity rather than a user's.

        - `type: optional "agent_actor"`

          default: agent_actor

        - `agent_id: string`

          The agent's ID, such as "cagt_01HX...".

      - `AdminAPIKeyActor object`

        - `type: optional "admin_api_key_actor"`

          default: admin_api_key_actor

        - `admin_api_key_id: string`

        - `ip_address: string`

        - `user_agent: string`

      - `ServiceAccountActor object`

        - `type: optional "service_account_actor"`

          default: service_account_actor

        - `ip_address: string`

        - `service_account_id: string`

        - `user_agent: string`

      - `ScimDirectorySyncActor object`

        - `type: optional "scim_directory_sync_actor"`

          default: scim_directory_sync_actor

        - `directory_id: string`

        - `workos_event_id: string`

        - `idp_connection_type: optional string or null`

      - `FederatedIdentityActor object`

        A federated external workload authenticated via a verified OIDC token.

        Carries the verified issuer, subject, and audience claims from the
        presented JWT.

        - `type: optional "federated_identity_actor"`

          default: federated_identity_actor

        - `issuer: string`

        - `subject: string`

        - `audience: optional array of string`

        - `ip_address: optional string or null`

        - `user_agent: optional string or null`

      - `FederatedActor object`

        An external identity asserted by a trusted provider — a cloud-provider
        gateway or a customer-registered federation issuer — acting without an
        Anthropic-provisioned account or service account.

        - `type: optional "federated_actor"`

          default: federated_actor

        - `provider: Aws or Azure or Gcp or Oidc`

          - `Aws object`

            Asserting party: the AWS account the organization is bound to.

            - `type: optional "aws"`

              default: aws

            - `account_id: string`

            - `signed_principal: string`

              The AWS-signed ARN of the IAM principal that requested the token.

          - `Azure object`

            Asserting party: the Azure subscription the organization is bound to.

            - `type: optional "azure"`

              default: azure

            - `subscription_id: string`

          - `Gcp object`

            Asserting party: the GCP project the organization is bound to.

            - `type: optional "gcp"`

              default: gcp

            - `project_number: string`

          - `Oidc object`

            Asserting party: a customer-registered OIDC federation issuer.

            - `type: optional "oidc"`

              default: oidc

            - `issuer: optional string or null`

              The federation issuer's URL. Null when the presented credential failed verification.

        - `ip_address: optional string or null`

        - `subject: optional string or null`

          The provider's verified identifier for the caller; its form depends on the provider.

        - `user_agent: optional string or null`

      - `AttestedDeviceActor object`

        An attested mobile device authenticated via Apple App Attest.

        - `type: optional "attested_device_actor"`

          default: attested_device_actor

        - `external_client_id: string`

        - `kid_hash: string`

        - `ip_address: optional string or null`

        - `user_agent: optional string or null`

    - `claude_file_id: string`

      Tagged ID of the file that was deleted, e.g. "claude_file_01HX...".

    - `claude_project_id: string`

      Tagged ID of the project the file was deleted from, e.g. "claude_proj_01HX...".

    - `id: optional string`

      Unique identifier for the activity e.g. 'activity_abcd1234'

    - `created_at: optional string`

      When this activity occurred.

      format: date-time

    - `organization_id: optional string or null`

      Organization ID this activity is associated with

    - `organization_uuid: optional string or null`

      Organization UUID where the activity occurred. Null when the activity is not tied to an organization (for example, login and logout events or calls to the Compliance API).

  - `ClaudeProjectFileDeletionFailed object`

    A request to delete a file from a Claude project failed.

    - `type: optional "claude_project_file_deletion_failed"`

      default: claude_project_file_deletion_failed

    - `actor: APIActor or UserActor or UnauthenticatedUserActor or 9 more`

      - `APIActor object`

        - `type: optional "api_actor"`

          default: api_actor

        - `api_key_id: string`

        - `ip_address: string`

        - `user_agent: string`

      - `UserActor object`

        - `type: optional "user_actor"`

          default: user_actor

        - `email_address: string`

          format: email

        - `ip_address: string`

        - `user_agent: string`

        - `user_id: string`

      - `UnauthenticatedUserActor object`

        - `type: optional "unauthenticated_user_actor"`

          default: unauthenticated_user_actor

        - `ip_address: string`

        - `user_agent: string`

        - `unauthenticated_email_address: optional string or null`

          format: email

      - `AnthropicActor object`

        - `type: optional "anthropic_actor"`

          default: anthropic_actor

        - `email_address: optional string or null`

          format: email

      - `SystemActor object`

        Automated background processing performed by Anthropic systems, acting
        without a user or customer credential.

        - `type: optional "system_actor"`

          default: system_actor

        - `service: optional string or null`

          Name of the automated process that performed the action, when known.

      - `AgentActor object`

        An agent acting under its own identity rather than a user's.

        - `type: optional "agent_actor"`

          default: agent_actor

        - `agent_id: string`

          The agent's ID, such as "cagt_01HX...".

      - `AdminAPIKeyActor object`

        - `type: optional "admin_api_key_actor"`

          default: admin_api_key_actor

        - `admin_api_key_id: string`

        - `ip_address: string`

        - `user_agent: string`

      - `ServiceAccountActor object`

        - `type: optional "service_account_actor"`

          default: service_account_actor

        - `ip_address: string`

        - `service_account_id: string`

        - `user_agent: string`

      - `ScimDirectorySyncActor object`

        - `type: optional "scim_directory_sync_actor"`

          default: scim_directory_sync_actor

        - `directory_id: string`

        - `workos_event_id: string`

        - `idp_connection_type: optional string or null`

      - `FederatedIdentityActor object`

        A federated external workload authenticated via a verified OIDC token.

        Carries the verified issuer, subject, and audience claims from the
        presented JWT.

        - `type: optional "federated_identity_actor"`

          default: federated_identity_actor

        - `issuer: string`

        - `subject: string`

        - `audience: optional array of string`

        - `ip_address: optional string or null`

        - `user_agent: optional string or null`

      - `FederatedActor object`

        An external identity asserted by a trusted provider — a cloud-provider
        gateway or a customer-registered federation issuer — acting without an
        Anthropic-provisioned account or service account.

        - `type: optional "federated_actor"`

          default: federated_actor

        - `provider: Aws or Azure or Gcp or Oidc`

          - `Aws object`

            Asserting party: the AWS account the organization is bound to.

            - `type: optional "aws"`

              default: aws

            - `account_id: string`

            - `signed_principal: string`

              The AWS-signed ARN of the IAM principal that requested the token.

          - `Azure object`

            Asserting party: the Azure subscription the organization is bound to.

            - `type: optional "azure"`

              default: azure

            - `subscription_id: string`

          - `Gcp object`

            Asserting party: the GCP project the organization is bound to.

            - `type: optional "gcp"`

              default: gcp

            - `project_number: string`

          - `Oidc object`

            Asserting party: a customer-registered OIDC federation issuer.

            - `type: optional "oidc"`

              default: oidc

            - `issuer: optional string or null`

              The federation issuer's URL. Null when the presented credential failed verification.

        - `ip_address: optional string or null`

        - `subject: optional string or null`

          The provider's verified identifier for the caller; its form depends on the provider.

        - `user_agent: optional string or null`

      - `AttestedDeviceActor object`

        An attested mobile device authenticated via Apple App Attest.

        - `type: optional "attested_device_actor"`

          default: attested_device_actor

        - `external_client_id: string`

        - `kid_hash: string`

        - `ip_address: optional string or null`

        - `user_agent: optional string or null`

    - `claude_project_id: string`

      Tagged ID of the project the deletion targeted, e.g. "claude_proj_01HX...".

    - `id: optional string`

      Unique identifier for the activity e.g. 'activity_abcd1234'

    - `claude_file_id: optional string or null`

      Tagged ID of the file that was not deleted, e.g. "claude_file_01HX...".

    - `created_at: optional string`

      When this activity occurred.

      format: date-time

    - `organization_id: optional string or null`

      Organization ID this activity is associated with

    - `organization_uuid: optional string or null`

      Organization UUID where the activity occurred. Null when the activity is not tied to an organization (for example, login and logout events or calls to the Compliance API).

  - `ClaudeProjectFileUploaded object`

    A file was uploaded to a Claude project.

    - `type: optional "claude_project_file_uploaded"`

      default: claude_project_file_uploaded

    - `actor: APIActor or UserActor or UnauthenticatedUserActor or 9 more`

      - `APIActor object`

        - `type: optional "api_actor"`

          default: api_actor

        - `api_key_id: string`

        - `ip_address: string`

        - `user_agent: string`

      - `UserActor object`

        - `type: optional "user_actor"`

          default: user_actor

        - `email_address: string`

          format: email

        - `ip_address: string`

        - `user_agent: string`

        - `user_id: string`

      - `UnauthenticatedUserActor object`

        - `type: optional "unauthenticated_user_actor"`

          default: unauthenticated_user_actor

        - `ip_address: string`

        - `user_agent: string`

        - `unauthenticated_email_address: optional string or null`

          format: email

      - `AnthropicActor object`

        - `type: optional "anthropic_actor"`

          default: anthropic_actor

        - `email_address: optional string or null`

          format: email

      - `SystemActor object`

        Automated background processing performed by Anthropic systems, acting
        without a user or customer credential.

        - `type: optional "system_actor"`

          default: system_actor

        - `service: optional string or null`

          Name of the automated process that performed the action, when known.

      - `AgentActor object`

        An agent acting under its own identity rather than a user's.

        - `type: optional "agent_actor"`

          default: agent_actor

        - `agent_id: string`

          The agent's ID, such as "cagt_01HX...".

      - `AdminAPIKeyActor object`

        - `type: optional "admin_api_key_actor"`

          default: admin_api_key_actor

        - `admin_api_key_id: string`

        - `ip_address: string`

        - `user_agent: string`

      - `ServiceAccountActor object`

        - `type: optional "service_account_actor"`

          default: service_account_actor

        - `ip_address: string`

        - `service_account_id: string`

        - `user_agent: string`

      - `ScimDirectorySyncActor object`

        - `type: optional "scim_directory_sync_actor"`

          default: scim_directory_sync_actor

        - `directory_id: string`

        - `workos_event_id: string`

        - `idp_connection_type: optional string or null`

      - `FederatedIdentityActor object`

        A federated external workload authenticated via a verified OIDC token.

        Carries the verified issuer, subject, and audience claims from the
        presented JWT.

        - `type: optional "federated_identity_actor"`

          default: federated_identity_actor

        - `issuer: string`

        - `subject: string`

        - `audience: optional array of string`

        - `ip_address: optional string or null`

        - `user_agent: optional string or null`

      - `FederatedActor object`

        An external identity asserted by a trusted provider — a cloud-provider
        gateway or a customer-registered federation issuer — acting without an
        Anthropic-provisioned account or service account.

        - `type: optional "federated_actor"`

          default: federated_actor

        - `provider: Aws or Azure or Gcp or Oidc`

          - `Aws object`

            Asserting party: the AWS account the organization is bound to.

            - `type: optional "aws"`

              default: aws

            - `account_id: string`

            - `signed_principal: string`

              The AWS-signed ARN of the IAM principal that requested the token.

          - `Azure object`

            Asserting party: the Azure subscription the organization is bound to.

            - `type: optional "azure"`

              default: azure

            - `subscription_id: string`

          - `Gcp object`

            Asserting party: the GCP project the organization is bound to.

            - `type: optional "gcp"`

              default: gcp

            - `project_number: string`

          - `Oidc object`

            Asserting party: a customer-registered OIDC federation issuer.

            - `type: optional "oidc"`

              default: oidc

            - `issuer: optional string or null`

              The federation issuer's URL. Null when the presented credential failed verification.

        - `ip_address: optional string or null`

        - `subject: optional string or null`

          The provider's verified identifier for the caller; its form depends on the provider.

        - `user_agent: optional string or null`

      - `AttestedDeviceActor object`

        An attested mobile device authenticated via Apple App Attest.

        - `type: optional "attested_device_actor"`

          default: attested_device_actor

        - `external_client_id: string`

        - `kid_hash: string`

        - `ip_address: optional string or null`

        - `user_agent: optional string or null`

    - `claude_file_id: string`

      Tagged ID of the file that was uploaded, e.g. "claude_file_01HX...".

    - `claude_project_id: string`

      Tagged ID of the project the file was uploaded to, e.g. "claude_proj_01HX...".

    - `id: optional string`

      Unique identifier for the activity e.g. 'activity_abcd1234'

    - `created_at: optional string`

      When this activity occurred.

      format: date-time

    - `inference_hooks_not_checked_reason: optional "circuit_breaker_tripped" or "failed_open" or "unspecified" or null`

      Why this file was stored with no verdict from the Inference hooks endpoint. Absent when the file was checked. Absence does not prove that a check ran. The field is also absent in shadow mode, when the Inference hooks rollout percentage left the file out, where no check applies to this upload, and on records from before this field existed.

      - `"circuit_breaker_tripped"`

      - `"failed_open"`

      - `"unspecified"`

    - `organization_id: optional string or null`

      Organization ID this activity is associated with

    - `organization_uuid: optional string or null`

      Organization UUID where the activity occurred. Null when the activity is not tied to an organization (for example, login and logout events or calls to the Compliance API).

    - `purview_sensitivity_labels: optional Found or NotApplicable or Unreadable or NotChecked or null`

      The Microsoft Purview sensitivity labels that the file had when it was uploaded. Null or absent when no answer was recorded, for example because Anthropic had not enabled this field for the organization when the file was uploaded. An absent value does not show that the field was off. Only `found` with an empty `labels` means that the file had no label. `found` alone does not mean that the file had one, so a rule that looks for labeled files must test the entries of `labels` and not only `type`. Treat a `type` that you do not recognize as an answer that is not known. The values come from unsigned text inside the file, so they are a signal to alert on and not proof of how the file is classified. They are not encrypted with the organization's customer-managed key, if it has one.

      - `Found object`

        The file's labels were read. If `labels` is empty, every place where a file of this type can store a label was read, and the file has no label other than ones marked disabled or removed.

        - `type: optional "found"`

          default: found

        - `labels: optional array of object`

          The labels that the file applies, in no particular order: at most 16, and no two with the same `label_id` and `entra_tenant_id`. If there is at least one, others may exist, because part of the file could not be read, the file names more than 16, or an ID in it is not a GUID.

          - `label_id: string`

            ID of the label in Microsoft Purview, a lowercase GUID.

          - `entra_tenant_id: optional string or null`

            Directory (tenant) ID of the Microsoft Entra tenant that the label belongs to, a lowercase GUID. Null or absent when the file does not name exactly one tenant for the label, or names something that is not a GUID.

          - `has_protection: optional boolean or null`

            Whether the file says that the label encrypts it. Null or absent when the file does not say.

          - `label_name: optional string or null`

            The name that the file gives the label, at most 256 characters. Returned only in file metadata and on the files of chat messages, not in the Activity Feed. It can differ from the label's display name in Microsoft Purview, so use `label_id` to look that up. Null or absent when no name was recorded, for example because the file stores no usable name or was uploaded before Anthropic began recording names.

          - `set_at: optional string or null`

            When the file says the label was applied, in UTC and whole seconds. Null or absent when it gives no time that can be read.

            format: date-time

      - `NotApplicable object`

        Labels are not read from files of this type, whether or not such a file could hold one.

        - `type: optional "not_applicable"`

          default: not_applicable

      - `Unreadable object`

        No label could be read because of the file itself, for example because it is damaged or in an older Office format such as .doc.

        - `type: optional "unreadable"`

          default: unreadable

      - `NotChecked object`

        The read was not made or not completed for a reason that has nothing to do with the file's content, such as a timeout.

        - `type: optional "not_checked"`

          default: not_checked

    - `filename: optional string or null`

      **Deprecated**

      No longer populated: the feed carries the object id; resolve the name via the Compliance API.

  - `ClaudeProjectReported object`

    A Claude project was reported.

    - `type: optional "claude_project_reported"`

      default: claude_project_reported

    - `actor: APIActor or UserActor or UnauthenticatedUserActor or 9 more`

      - `APIActor object`

        - `type: optional "api_actor"`

          default: api_actor

        - `api_key_id: string`

        - `ip_address: string`

        - `user_agent: string`

      - `UserActor object`

        - `type: optional "user_actor"`

          default: user_actor

        - `email_address: string`

          format: email

        - `ip_address: string`

        - `user_agent: string`

        - `user_id: string`

      - `UnauthenticatedUserActor object`

        - `type: optional "unauthenticated_user_actor"`

          default: unauthenticated_user_actor

        - `ip_address: string`

        - `user_agent: string`

        - `unauthenticated_email_address: optional string or null`

          format: email

      - `AnthropicActor object`

        - `type: optional "anthropic_actor"`

          default: anthropic_actor

        - `email_address: optional string or null`

          format: email

      - `SystemActor object`

        Automated background processing performed by Anthropic systems, acting
        without a user or customer credential.

        - `type: optional "system_actor"`

          default: system_actor

        - `service: optional string or null`

          Name of the automated process that performed the action, when known.

      - `AgentActor object`

        An agent acting under its own identity rather than a user's.

        - `type: optional "agent_actor"`

          default: agent_actor

        - `agent_id: string`

          The agent's ID, such as "cagt_01HX...".

      - `AdminAPIKeyActor object`

        - `type: optional "admin_api_key_actor"`

          default: admin_api_key_actor

        - `admin_api_key_id: string`

        - `ip_address: string`

        - `user_agent: string`

      - `ServiceAccountActor object`

        - `type: optional "service_account_actor"`

          default: service_account_actor

        - `ip_address: string`

        - `service_account_id: string`

        - `user_agent: string`

      - `ScimDirectorySyncActor object`

        - `type: optional "scim_directory_sync_actor"`

          default: scim_directory_sync_actor

        - `directory_id: string`

        - `workos_event_id: string`

        - `idp_connection_type: optional string or null`

      - `FederatedIdentityActor object`

        A federated external workload authenticated via a verified OIDC token.

        Carries the verified issuer, subject, and audience claims from the
        presented JWT.

        - `type: optional "federated_identity_actor"`

          default: federated_identity_actor

        - `issuer: string`

        - `subject: string`

        - `audience: optional array of string`

        - `ip_address: optional string or null`

        - `user_agent: optional string or null`

      - `FederatedActor object`

        An external identity asserted by a trusted provider — a cloud-provider
        gateway or a customer-registered federation issuer — acting without an
        Anthropic-provisioned account or service account.

        - `type: optional "federated_actor"`

          default: federated_actor

        - `provider: Aws or Azure or Gcp or Oidc`

          - `Aws object`

            Asserting party: the AWS account the organization is bound to.

            - `type: optional "aws"`

              default: aws

            - `account_id: string`

            - `signed_principal: string`

              The AWS-signed ARN of the IAM principal that requested the token.

          - `Azure object`

            Asserting party: the Azure subscription the organization is bound to.

            - `type: optional "azure"`

              default: azure

            - `subscription_id: string`

          - `Gcp object`

            Asserting party: the GCP project the organization is bound to.

            - `type: optional "gcp"`

              default: gcp

            - `project_number: string`

          - `Oidc object`

            Asserting party: a customer-registered OIDC federation issuer.

            - `type: optional "oidc"`

              default: oidc

            - `issuer: optional string or null`

              The federation issuer's URL. Null when the presented credential failed verification.

        - `ip_address: optional string or null`

        - `subject: optional string or null`

          The provider's verified identifier for the caller; its form depends on the provider.

        - `user_agent: optional string or null`

      - `AttestedDeviceActor object`

        An attested mobile device authenticated via Apple App Attest.

        - `type: optional "attested_device_actor"`

          default: attested_device_actor

        - `external_client_id: string`

        - `kid_hash: string`

        - `ip_address: optional string or null`

        - `user_agent: optional string or null`

    - `claude_project_id: string`

      Tagged ID of the project that was reported, e.g. "claude_proj_01HX...".

    - `id: optional string`

      Unique identifier for the activity e.g. 'activity_abcd1234'

    - `created_at: optional string`

      When this activity occurred.

      format: date-time

    - `organization_id: optional string or null`

      Organization ID this activity is associated with

    - `organization_uuid: optional string or null`

      Organization UUID where the activity occurred. Null when the activity is not tied to an organization (for example, login and logout events or calls to the Compliance API).

  - `ClaudeProjectSharingUpdated object`

    A Claude project's sharing settings were updated.

    - `type: optional "claude_project_sharing_updated"`

      default: claude_project_sharing_updated

    - `actor: APIActor or UserActor or UnauthenticatedUserActor or 9 more`

      - `APIActor object`

        - `type: optional "api_actor"`

          default: api_actor

        - `api_key_id: string`

        - `ip_address: string`

        - `user_agent: string`

      - `UserActor object`

        - `type: optional "user_actor"`

          default: user_actor

        - `email_address: string`

          format: email

        - `ip_address: string`

        - `user_agent: string`

        - `user_id: string`

      - `UnauthenticatedUserActor object`

        - `type: optional "unauthenticated_user_actor"`

          default: unauthenticated_user_actor

        - `ip_address: string`

        - `user_agent: string`

        - `unauthenticated_email_address: optional string or null`

          format: email

      - `AnthropicActor object`

        - `type: optional "anthropic_actor"`

          default: anthropic_actor

        - `email_address: optional string or null`

          format: email

      - `SystemActor object`

        Automated background processing performed by Anthropic systems, acting
        without a user or customer credential.

        - `type: optional "system_actor"`

          default: system_actor

        - `service: optional string or null`

          Name of the automated process that performed the action, when known.

      - `AgentActor object`

        An agent acting under its own identity rather than a user's.

        - `type: optional "agent_actor"`

          default: agent_actor

        - `agent_id: string`

          The agent's ID, such as "cagt_01HX...".

      - `AdminAPIKeyActor object`

        - `type: optional "admin_api_key_actor"`

          default: admin_api_key_actor

        - `admin_api_key_id: string`

        - `ip_address: string`

        - `user_agent: string`

      - `ServiceAccountActor object`

        - `type: optional "service_account_actor"`

          default: service_account_actor

        - `ip_address: string`

        - `service_account_id: string`

        - `user_agent: string`

      - `ScimDirectorySyncActor object`

        - `type: optional "scim_directory_sync_actor"`

          default: scim_directory_sync_actor

        - `directory_id: string`

        - `workos_event_id: string`

        - `idp_connection_type: optional string or null`

      - `FederatedIdentityActor object`

        A federated external workload authenticated via a verified OIDC token.

        Carries the verified issuer, subject, and audience claims from the
        presented JWT.

        - `type: optional "federated_identity_actor"`

          default: federated_identity_actor

        - `issuer: string`

        - `subject: string`

        - `audience: optional array of string`

        - `ip_address: optional string or null`

        - `user_agent: optional string or null`

      - `FederatedActor object`

        An external identity asserted by a trusted provider — a cloud-provider
        gateway or a customer-registered federation issuer — acting without an
        Anthropic-provisioned account or service account.

        - `type: optional "federated_actor"`

          default: federated_actor

        - `provider: Aws or Azure or Gcp or Oidc`

          - `Aws object`

            Asserting party: the AWS account the organization is bound to.

            - `type: optional "aws"`

              default: aws

            - `account_id: string`

            - `signed_principal: string`

              The AWS-signed ARN of the IAM principal that requested the token.

          - `Azure object`

            Asserting party: the Azure subscription the organization is bound to.

            - `type: optional "azure"`

              default: azure

            - `subscription_id: string`

          - `Gcp object`

            Asserting party: the GCP project the organization is bound to.

            - `type: optional "gcp"`

              default: gcp

            - `project_number: string`

          - `Oidc object`

            Asserting party: a customer-registered OIDC federation issuer.

            - `type: optional "oidc"`

              default: oidc

            - `issuer: optional string or null`

              The federation issuer's URL. Null when the presented credential failed verification.

        - `ip_address: optional string or null`

        - `subject: optional string or null`

          The provider's verified identifier for the caller; its form depends on the provider.

        - `user_agent: optional string or null`

      - `AttestedDeviceActor object`

        An attested mobile device authenticated via Apple App Attest.

        - `type: optional "attested_device_actor"`

          default: attested_device_actor

        - `external_client_id: string`

        - `kid_hash: string`

        - `ip_address: optional string or null`

        - `user_agent: optional string or null`

    - `audience: array of Public or Organization`

      Sharing audience for the project. If empty, it's only visible to the creating user.

      - `Public object`

        Sharing audience: public.

        - `type: optional "public"`

          default: public

      - `Organization object`

        Sharing audience: the project is visible to members of the owning organization.

        - `type: optional "organization"`

          default: organization

    - `claude_project_id: string`

      The project's identifier, e.g. "claude_proj_01Ab...".

    - `id: optional string`

      Unique identifier for the activity e.g. 'activity_abcd1234'

    - `created_at: optional string`

      When this activity occurred.

      format: date-time

    - `organization_id: optional string or null`

      Organization ID this activity is associated with

    - `organization_uuid: optional string or null`

      Organization UUID where the activity occurred. Null when the activity is not tied to an organization (for example, login and logout events or calls to the Compliance API).

  - `ClaudeProjectViewed object`

    A Claude project was viewed.

    - `type: optional "claude_project_viewed"`

      default: claude_project_viewed

    - `actor: APIActor or UserActor or UnauthenticatedUserActor or 9 more`

      - `APIActor object`

        - `type: optional "api_actor"`

          default: api_actor

        - `api_key_id: string`

        - `ip_address: string`

        - `user_agent: string`

      - `UserActor object`

        - `type: optional "user_actor"`

          default: user_actor

        - `email_address: string`

          format: email

        - `ip_address: string`

        - `user_agent: string`

        - `user_id: string`

      - `UnauthenticatedUserActor object`

        - `type: optional "unauthenticated_user_actor"`

          default: unauthenticated_user_actor

        - `ip_address: string`

        - `user_agent: string`

        - `unauthenticated_email_address: optional string or null`

          format: email

      - `AnthropicActor object`

        - `type: optional "anthropic_actor"`

          default: anthropic_actor

        - `email_address: optional string or null`

          format: email

      - `SystemActor object`

        Automated background processing performed by Anthropic systems, acting
        without a user or customer credential.

        - `type: optional "system_actor"`

          default: system_actor

        - `service: optional string or null`

          Name of the automated process that performed the action, when known.

      - `AgentActor object`

        An agent acting under its own identity rather than a user's.

        - `type: optional "agent_actor"`

          default: agent_actor

        - `agent_id: string`

          The agent's ID, such as "cagt_01HX...".

      - `AdminAPIKeyActor object`

        - `type: optional "admin_api_key_actor"`

          default: admin_api_key_actor

        - `admin_api_key_id: string`

        - `ip_address: string`

        - `user_agent: string`

      - `ServiceAccountActor object`

        - `type: optional "service_account_actor"`

          default: service_account_actor

        - `ip_address: string`

        - `service_account_id: string`

        - `user_agent: string`

      - `ScimDirectorySyncActor object`

        - `type: optional "scim_directory_sync_actor"`

          default: scim_directory_sync_actor

        - `directory_id: string`

        - `workos_event_id: string`

        - `idp_connection_type: optional string or null`

      - `FederatedIdentityActor object`

        A federated external workload authenticated via a verified OIDC token.

        Carries the verified issuer, subject, and audience claims from the
        presented JWT.

        - `type: optional "federated_identity_actor"`

          default: federated_identity_actor

        - `issuer: string`

        - `subject: string`

        - `audience: optional array of string`

        - `ip_address: optional string or null`

        - `user_agent: optional string or null`

      - `FederatedActor object`

        An external identity asserted by a trusted provider — a cloud-provider
        gateway or a customer-registered federation issuer — acting without an
        Anthropic-provisioned account or service account.

        - `type: optional "federated_actor"`

          default: federated_actor

        - `provider: Aws or Azure or Gcp or Oidc`

          - `Aws object`

            Asserting party: the AWS account the organization is bound to.

            - `type: optional "aws"`

              default: aws

            - `account_id: string`

            - `signed_principal: string`

              The AWS-signed ARN of the IAM principal that requested the token.

          - `Azure object`

            Asserting party: the Azure subscription the organization is bound to.

            - `type: optional "azure"`

              default: azure

            - `subscription_id: string`

          - `Gcp object`

            Asserting party: the GCP project the organization is bound to.

            - `type: optional "gcp"`

              default: gcp

            - `project_number: string`

          - `Oidc object`

            Asserting party: a customer-registered OIDC federation issuer.

            - `type: optional "oidc"`

              default: oidc

            - `issuer: optional string or null`

              The federation issuer's URL. Null when the presented credential failed verification.

        - `ip_address: optional string or null`

        - `subject: optional string or null`

          The provider's verified identifier for the caller; its form depends on the provider.

        - `user_agent: optional string or null`

      - `AttestedDeviceActor object`

        An attested mobile device authenticated via Apple App Attest.

        - `type: optional "attested_device_actor"`

          default: attested_device_actor

        - `external_client_id: string`

        - `kid_hash: string`

        - `ip_address: optional string or null`

        - `user_agent: optional string or null`

    - `claude_project_id: string`

      Tagged ID of the project that was viewed, e.g. "claude_proj_01HX...".

    - `id: optional string`

      Unique identifier for the activity e.g. 'activity_abcd1234'

    - `created_at: optional string`

      When this activity occurred.

      format: date-time

    - `organization_id: optional string or null`

      Organization ID this activity is associated with

    - `organization_uuid: optional string or null`

      Organization UUID where the activity occurred. Null when the activity is not tied to an organization (for example, login and logout events or calls to the Compliance API).

    - `preview_only: optional boolean or null`

      Whether only the project's summary metadata was viewed rather than the full project.

  - `ClaudePubsecIdentityConfigured object`

    SAML IdP configuration updated for a public sector organization.

    - `type: optional "claude_pubsec_identity_configured"`

      default: claude_pubsec_identity_configured

    - `actor: APIActor or UserActor or UnauthenticatedUserActor or 9 more`

      - `APIActor object`

        - `type: optional "api_actor"`

          default: api_actor

        - `api_key_id: string`

        - `ip_address: string`

        - `user_agent: string`

      - `UserActor object`

        - `type: optional "user_actor"`

          default: user_actor

        - `email_address: string`

          format: email

        - `ip_address: string`

        - `user_agent: string`

        - `user_id: string`

      - `UnauthenticatedUserActor object`

        - `type: optional "unauthenticated_user_actor"`

          default: unauthenticated_user_actor

        - `ip_address: string`

        - `user_agent: string`

        - `unauthenticated_email_address: optional string or null`

          format: email

      - `AnthropicActor object`

        - `type: optional "anthropic_actor"`

          default: anthropic_actor

        - `email_address: optional string or null`

          format: email

      - `SystemActor object`

        Automated background processing performed by Anthropic systems, acting
        without a user or customer credential.

        - `type: optional "system_actor"`

          default: system_actor

        - `service: optional string or null`

          Name of the automated process that performed the action, when known.

      - `AgentActor object`

        An agent acting under its own identity rather than a user's.

        - `type: optional "agent_actor"`

          default: agent_actor

        - `agent_id: string`

          The agent's ID, such as "cagt_01HX...".

      - `AdminAPIKeyActor object`

        - `type: optional "admin_api_key_actor"`

          default: admin_api_key_actor

        - `admin_api_key_id: string`

        - `ip_address: string`

        - `user_agent: string`

      - `ServiceAccountActor object`

        - `type: optional "service_account_actor"`

          default: service_account_actor

        - `ip_address: string`

        - `service_account_id: string`

        - `user_agent: string`

      - `ScimDirectorySyncActor object`

        - `type: optional "scim_directory_sync_actor"`

          default: scim_directory_sync_actor

        - `directory_id: string`

        - `workos_event_id: string`

        - `idp_connection_type: optional string or null`

      - `FederatedIdentityActor object`

        A federated external workload authenticated via a verified OIDC token.

        Carries the verified issuer, subject, and audience claims from the
        presented JWT.

        - `type: optional "federated_identity_actor"`

          default: federated_identity_actor

        - `issuer: string`

        - `subject: string`

        - `audience: optional array of string`

        - `ip_address: optional string or null`

        - `user_agent: optional string or null`

      - `FederatedActor object`

        An external identity asserted by a trusted provider — a cloud-provider
        gateway or a customer-registered federation issuer — acting without an
        Anthropic-provisioned account or service account.

        - `type: optional "federated_actor"`

          default: federated_actor

        - `provider: Aws or Azure or Gcp or Oidc`

          - `Aws object`

            Asserting party: the AWS account the organization is bound to.

            - `type: optional "aws"`

              default: aws

            - `account_id: string`

            - `signed_principal: string`

              The AWS-signed ARN of the IAM principal that requested the token.

          - `Azure object`

            Asserting party: the Azure subscription the organization is bound to.

            - `type: optional "azure"`

              default: azure

            - `subscription_id: string`

          - `Gcp object`

            Asserting party: the GCP project the organization is bound to.

            - `type: optional "gcp"`

              default: gcp

            - `project_number: string`

          - `Oidc object`

            Asserting party: a customer-registered OIDC federation issuer.

            - `type: optional "oidc"`

              default: oidc

            - `issuer: optional string or null`

              The federation issuer's URL. Null when the presented credential failed verification.

        - `ip_address: optional string or null`

        - `subject: optional string or null`

          The provider's verified identifier for the caller; its form depends on the provider.

        - `user_agent: optional string or null`

      - `AttestedDeviceActor object`

        An attested mobile device authenticated via Apple App Attest.

        - `type: optional "attested_device_actor"`

          default: attested_device_actor

        - `external_client_id: string`

        - `kid_hash: string`

        - `ip_address: optional string or null`

        - `user_agent: optional string or null`

    - `idp_saml_config_updated: boolean`

    - `magic_link_toggled: boolean`

    - `id: optional string`

      Unique identifier for the activity e.g. 'activity_abcd1234'

    - `created_at: optional string`

      When this activity occurred.

      format: date-time

    - `magic_link_enabled: optional boolean or null`

    - `organization_id: optional string or null`

      Organization ID this activity is associated with

    - `organization_uuid: optional string or null`

      Organization UUID where the activity occurred. Null when the activity is not tied to an organization (for example, login and logout events or calls to the Compliance API).

  - `RbacRoleAssigned object`

    Admin assigned an RBAC custom role to a principal.

    - `type: optional "rbac_role_assigned"`

      default: rbac_role_assigned

    - `actor: APIActor or UserActor or UnauthenticatedUserActor or 9 more`

      - `APIActor object`

        - `type: optional "api_actor"`

          default: api_actor

        - `api_key_id: string`

        - `ip_address: string`

        - `user_agent: string`

      - `UserActor object`

        - `type: optional "user_actor"`

          default: user_actor

        - `email_address: string`

          format: email

        - `ip_address: string`

        - `user_agent: string`

        - `user_id: string`

      - `UnauthenticatedUserActor object`

        - `type: optional "unauthenticated_user_actor"`

          default: unauthenticated_user_actor

        - `ip_address: string`

        - `user_agent: string`

        - `unauthenticated_email_address: optional string or null`

          format: email

      - `AnthropicActor object`

        - `type: optional "anthropic_actor"`

          default: anthropic_actor

        - `email_address: optional string or null`

          format: email

      - `SystemActor object`

        Automated background processing performed by Anthropic systems, acting
        without a user or customer credential.

        - `type: optional "system_actor"`

          default: system_actor

        - `service: optional string or null`

          Name of the automated process that performed the action, when known.

      - `AgentActor object`

        An agent acting under its own identity rather than a user's.

        - `type: optional "agent_actor"`

          default: agent_actor

        - `agent_id: string`

          The agent's ID, such as "cagt_01HX...".

      - `AdminAPIKeyActor object`

        - `type: optional "admin_api_key_actor"`

          default: admin_api_key_actor

        - `admin_api_key_id: string`

        - `ip_address: string`

        - `user_agent: string`

      - `ServiceAccountActor object`

        - `type: optional "service_account_actor"`

          default: service_account_actor

        - `ip_address: string`

        - `service_account_id: string`

        - `user_agent: string`

      - `ScimDirectorySyncActor object`

        - `type: optional "scim_directory_sync_actor"`

          default: scim_directory_sync_actor

        - `directory_id: string`

        - `workos_event_id: string`

        - `idp_connection_type: optional string or null`

      - `FederatedIdentityActor object`

        A federated external workload authenticated via a verified OIDC token.

        Carries the verified issuer, subject, and audience claims from the
        presented JWT.

        - `type: optional "federated_identity_actor"`

          default: federated_identity_actor

        - `issuer: string`

        - `subject: string`

        - `audience: optional array of string`

        - `ip_address: optional string or null`

        - `user_agent: optional string or null`

      - `FederatedActor object`

        An external identity asserted by a trusted provider — a cloud-provider
        gateway or a customer-registered federation issuer — acting without an
        Anthropic-provisioned account or service account.

        - `type: optional "federated_actor"`

          default: federated_actor

        - `provider: Aws or Azure or Gcp or Oidc`

          - `Aws object`

            Asserting party: the AWS account the organization is bound to.

            - `type: optional "aws"`

              default: aws

            - `account_id: string`

            - `signed_principal: string`

              The AWS-signed ARN of the IAM principal that requested the token.

          - `Azure object`

            Asserting party: the Azure subscription the organization is bound to.

            - `type: optional "azure"`

              default: azure

            - `subscription_id: string`

          - `Gcp object`

            Asserting party: the GCP project the organization is bound to.

            - `type: optional "gcp"`

              default: gcp

            - `project_number: string`

          - `Oidc object`

            Asserting party: a customer-registered OIDC federation issuer.

            - `type: optional "oidc"`

              default: oidc

            - `issuer: optional string or null`

              The federation issuer's URL. Null when the presented credential failed verification.

        - `ip_address: optional string or null`

        - `subject: optional string or null`

          The provider's verified identifier for the caller; its form depends on the provider.

        - `user_agent: optional string or null`

      - `AttestedDeviceActor object`

        An attested mobile device authenticated via Apple App Attest.

        - `type: optional "attested_device_actor"`

          default: attested_device_actor

        - `external_client_id: string`

        - `kid_hash: string`

        - `ip_address: optional string or null`

        - `user_agent: optional string or null`

    - `principal_id: string`

      Tagged ID of the principal

    - `principal_type: string`

      Type of principal: account, group, or service_account

    - `role_id: string`

      Tagged ID of the role

    - `id: optional string`

      Unique identifier for the activity e.g. 'activity_abcd1234'

    - `created_at: optional string`

      When this activity occurred.

      format: date-time

    - `organization_id: optional string or null`

      Organization ID this activity is associated with

    - `organization_uuid: optional string or null`

      Organization UUID where the activity occurred. Null when the activity is not tied to an organization (for example, login and logout events or calls to the Compliance API).

  - `RbacRoleCreated object`

    Admin created an RBAC custom role.

    - `type: optional "rbac_role_created"`

      default: rbac_role_created

    - `actor: APIActor or UserActor or UnauthenticatedUserActor or 9 more`

      - `APIActor object`

        - `type: optional "api_actor"`

          default: api_actor

        - `api_key_id: string`

        - `ip_address: string`

        - `user_agent: string`

      - `UserActor object`

        - `type: optional "user_actor"`

          default: user_actor

        - `email_address: string`

          format: email

        - `ip_address: string`

        - `user_agent: string`

        - `user_id: string`

      - `UnauthenticatedUserActor object`

        - `type: optional "unauthenticated_user_actor"`

          default: unauthenticated_user_actor

        - `ip_address: string`

        - `user_agent: string`

        - `unauthenticated_email_address: optional string or null`

          format: email

      - `AnthropicActor object`

        - `type: optional "anthropic_actor"`

          default: anthropic_actor

        - `email_address: optional string or null`

          format: email

      - `SystemActor object`

        Automated background processing performed by Anthropic systems, acting
        without a user or customer credential.

        - `type: optional "system_actor"`

          default: system_actor

        - `service: optional string or null`

          Name of the automated process that performed the action, when known.

      - `AgentActor object`

        An agent acting under its own identity rather than a user's.

        - `type: optional "agent_actor"`

          default: agent_actor

        - `agent_id: string`

          The agent's ID, such as "cagt_01HX...".

      - `AdminAPIKeyActor object`

        - `type: optional "admin_api_key_actor"`

          default: admin_api_key_actor

        - `admin_api_key_id: string`

        - `ip_address: string`

        - `user_agent: string`

      - `ServiceAccountActor object`

        - `type: optional "service_account_actor"`

          default: service_account_actor

        - `ip_address: string`

        - `service_account_id: string`

        - `user_agent: string`

      - `ScimDirectorySyncActor object`

        - `type: optional "scim_directory_sync_actor"`

          default: scim_directory_sync_actor

        - `directory_id: string`

        - `workos_event_id: string`

        - `idp_connection_type: optional string or null`

      - `FederatedIdentityActor object`

        A federated external workload authenticated via a verified OIDC token.

        Carries the verified issuer, subject, and audience claims from the
        presented JWT.

        - `type: optional "federated_identity_actor"`

          default: federated_identity_actor

        - `issuer: string`

        - `subject: string`

        - `audience: optional array of string`

        - `ip_address: optional string or null`

        - `user_agent: optional string or null`

      - `FederatedActor object`

        An external identity asserted by a trusted provider — a cloud-provider
        gateway or a customer-registered federation issuer — acting without an
        Anthropic-provisioned account or service account.

        - `type: optional "federated_actor"`

          default: federated_actor

        - `provider: Aws or Azure or Gcp or Oidc`

          - `Aws object`

            Asserting party: the AWS account the organization is bound to.

            - `type: optional "aws"`

              default: aws

            - `account_id: string`

            - `signed_principal: string`

              The AWS-signed ARN of the IAM principal that requested the token.

          - `Azure object`

            Asserting party: the Azure subscription the organization is bound to.

            - `type: optional "azure"`

              default: azure

            - `subscription_id: string`

          - `Gcp object`

            Asserting party: the GCP project the organization is bound to.

            - `type: optional "gcp"`

              default: gcp

            - `project_number: string`

          - `Oidc object`

            Asserting party: a customer-registered OIDC federation issuer.

            - `type: optional "oidc"`

              default: oidc

            - `issuer: optional string or null`

              The federation issuer's URL. Null when the presented credential failed verification.

        - `ip_address: optional string or null`

        - `subject: optional string or null`

          The provider's verified identifier for the caller; its form depends on the provider.

        - `user_agent: optional string or null`

      - `AttestedDeviceActor object`

        An attested mobile device authenticated via Apple App Attest.

        - `type: optional "attested_device_actor"`

          default: attested_device_actor

        - `external_client_id: string`

        - `kid_hash: string`

        - `ip_address: optional string or null`

        - `user_agent: optional string or null`

    - `role_id: string`

      Tagged ID of the created role

    - `role_name: string`

      Name of the created role

    - `id: optional string`

      Unique identifier for the activity e.g. 'activity_abcd1234'

    - `created_at: optional string`

      When this activity occurred.

      format: date-time

    - `organization_id: optional string or null`

      Organization ID this activity is associated with

    - `organization_uuid: optional string or null`

      Organization UUID where the activity occurred. Null when the activity is not tied to an organization (for example, login and logout events or calls to the Compliance API).

  - `RbacRoleDeleted object`

    Admin deleted an RBAC custom role.

    - `type: optional "rbac_role_deleted"`

      default: rbac_role_deleted

    - `actor: APIActor or UserActor or UnauthenticatedUserActor or 9 more`

      - `APIActor object`

        - `type: optional "api_actor"`

          default: api_actor

        - `api_key_id: string`

        - `ip_address: string`

        - `user_agent: string`

      - `UserActor object`

        - `type: optional "user_actor"`

          default: user_actor

        - `email_address: string`

          format: email

        - `ip_address: string`

        - `user_agent: string`

        - `user_id: string`

      - `UnauthenticatedUserActor object`

        - `type: optional "unauthenticated_user_actor"`

          default: unauthenticated_user_actor

        - `ip_address: string`

        - `user_agent: string`

        - `unauthenticated_email_address: optional string or null`

          format: email

      - `AnthropicActor object`

        - `type: optional "anthropic_actor"`

          default: anthropic_actor

        - `email_address: optional string or null`

          format: email

      - `SystemActor object`

        Automated background processing performed by Anthropic systems, acting
        without a user or customer credential.

        - `type: optional "system_actor"`

          default: system_actor

        - `service: optional string or null`

          Name of the automated process that performed the action, when known.

      - `AgentActor object`

        An agent acting under its own identity rather than a user's.

        - `type: optional "agent_actor"`

          default: agent_actor

        - `agent_id: string`

          The agent's ID, such as "cagt_01HX...".

      - `AdminAPIKeyActor object`

        - `type: optional "admin_api_key_actor"`

          default: admin_api_key_actor

        - `admin_api_key_id: string`

        - `ip_address: string`

        - `user_agent: string`

      - `ServiceAccountActor object`

        - `type: optional "service_account_actor"`

          default: service_account_actor

        - `ip_address: string`

        - `service_account_id: string`

        - `user_agent: string`

      - `ScimDirectorySyncActor object`

        - `type: optional "scim_directory_sync_actor"`

          default: scim_directory_sync_actor

        - `directory_id: string`

        - `workos_event_id: string`

        - `idp_connection_type: optional string or null`

      - `FederatedIdentityActor object`

        A federated external workload authenticated via a verified OIDC token.

        Carries the verified issuer, subject, and audience claims from the
        presented JWT.

        - `type: optional "federated_identity_actor"`

          default: federated_identity_actor

        - `issuer: string`

        - `subject: string`

        - `audience: optional array of string`

        - `ip_address: optional string or null`

        - `user_agent: optional string or null`

      - `FederatedActor object`

        An external identity asserted by a trusted provider — a cloud-provider
        gateway or a customer-registered federation issuer — acting without an
        Anthropic-provisioned account or service account.

        - `type: optional "federated_actor"`

          default: federated_actor

        - `provider: Aws or Azure or Gcp or Oidc`

          - `Aws object`

            Asserting party: the AWS account the organization is bound to.

            - `type: optional "aws"`

              default: aws

            - `account_id: string`

            - `signed_principal: string`

              The AWS-signed ARN of the IAM principal that requested the token.

          - `Azure object`

            Asserting party: the Azure subscription the organization is bound to.

            - `type: optional "azure"`

              default: azure

            - `subscription_id: string`

          - `Gcp object`

            Asserting party: the GCP project the organization is bound to.

            - `type: optional "gcp"`

              default: gcp

            - `project_number: string`

          - `Oidc object`

            Asserting party: a customer-registered OIDC federation issuer.

            - `type: optional "oidc"`

              default: oidc

            - `issuer: optional string or null`

              The federation issuer's URL. Null when the presented credential failed verification.

        - `ip_address: optional string or null`

        - `subject: optional string or null`

          The provider's verified identifier for the caller; its form depends on the provider.

        - `user_agent: optional string or null`

      - `AttestedDeviceActor object`

        An attested mobile device authenticated via Apple App Attest.

        - `type: optional "attested_device_actor"`

          default: attested_device_actor

        - `external_client_id: string`

        - `kid_hash: string`

        - `ip_address: optional string or null`

        - `user_agent: optional string or null`

    - `role_id: string`

      Tagged ID of the deleted role

    - `id: optional string`

      Unique identifier for the activity e.g. 'activity_abcd1234'

    - `created_at: optional string`

      When this activity occurred.

      format: date-time

    - `organization_id: optional string or null`

      Organization ID this activity is associated with

    - `organization_uuid: optional string or null`

      Organization UUID where the activity occurred. Null when the activity is not tied to an organization (for example, login and logout events or calls to the Compliance API).

  - `RbacRoleGrantUpdated object`

    Admin requested a capability grant for an RBAC custom role, or removed it.

    Records the admin's change to the role. Whether the grant is currently in
    effect on the role is reported separately.

    - `type: optional "rbac_role_grant_updated"`

      default: rbac_role_grant_updated

    - `action: "removed" or "requested" or "unspecified"`

      Whether the grant was requested for the role or removed from it

      - `"removed"`

      - `"requested"`

      - `"unspecified"`

    - `actor: APIActor or UserActor or UnauthenticatedUserActor or 9 more`

      - `APIActor object`

        - `type: optional "api_actor"`

          default: api_actor

        - `api_key_id: string`

        - `ip_address: string`

        - `user_agent: string`

      - `UserActor object`

        - `type: optional "user_actor"`

          default: user_actor

        - `email_address: string`

          format: email

        - `ip_address: string`

        - `user_agent: string`

        - `user_id: string`

      - `UnauthenticatedUserActor object`

        - `type: optional "unauthenticated_user_actor"`

          default: unauthenticated_user_actor

        - `ip_address: string`

        - `user_agent: string`

        - `unauthenticated_email_address: optional string or null`

          format: email

      - `AnthropicActor object`

        - `type: optional "anthropic_actor"`

          default: anthropic_actor

        - `email_address: optional string or null`

          format: email

      - `SystemActor object`

        Automated background processing performed by Anthropic systems, acting
        without a user or customer credential.

        - `type: optional "system_actor"`

          default: system_actor

        - `service: optional string or null`

          Name of the automated process that performed the action, when known.

      - `AgentActor object`

        An agent acting under its own identity rather than a user's.

        - `type: optional "agent_actor"`

          default: agent_actor

        - `agent_id: string`

          The agent's ID, such as "cagt_01HX...".

      - `AdminAPIKeyActor object`

        - `type: optional "admin_api_key_actor"`

          default: admin_api_key_actor

        - `admin_api_key_id: string`

        - `ip_address: string`

        - `user_agent: string`

      - `ServiceAccountActor object`

        - `type: optional "service_account_actor"`

          default: service_account_actor

        - `ip_address: string`

        - `service_account_id: string`

        - `user_agent: string`

      - `ScimDirectorySyncActor object`

        - `type: optional "scim_directory_sync_actor"`

          default: scim_directory_sync_actor

        - `directory_id: string`

        - `workos_event_id: string`

        - `idp_connection_type: optional string or null`

      - `FederatedIdentityActor object`

        A federated external workload authenticated via a verified OIDC token.

        Carries the verified issuer, subject, and audience claims from the
        presented JWT.

        - `type: optional "federated_identity_actor"`

          default: federated_identity_actor

        - `issuer: string`

        - `subject: string`

        - `audience: optional array of string`

        - `ip_address: optional string or null`

        - `user_agent: optional string or null`

      - `FederatedActor object`

        An external identity asserted by a trusted provider — a cloud-provider
        gateway or a customer-registered federation issuer — acting without an
        Anthropic-provisioned account or service account.

        - `type: optional "federated_actor"`

          default: federated_actor

        - `provider: Aws or Azure or Gcp or Oidc`

          - `Aws object`

            Asserting party: the AWS account the organization is bound to.

            - `type: optional "aws"`

              default: aws

            - `account_id: string`

            - `signed_principal: string`

              The AWS-signed ARN of the IAM principal that requested the token.

          - `Azure object`

            Asserting party: the Azure subscription the organization is bound to.

            - `type: optional "azure"`

              default: azure

            - `subscription_id: string`

          - `Gcp object`

            Asserting party: the GCP project the organization is bound to.

            - `type: optional "gcp"`

              default: gcp

            - `project_number: string`

          - `Oidc object`

            Asserting party: a customer-registered OIDC federation issuer.

            - `type: optional "oidc"`

              default: oidc

            - `issuer: optional string or null`

              The federation issuer's URL. Null when the presented credential failed verification.

        - `ip_address: optional string or null`

        - `subject: optional string or null`

          The provider's verified identifier for the caller; its form depends on the provider.

        - `user_agent: optional string or null`

      - `AttestedDeviceActor object`

        An attested mobile device authenticated via Apple App Attest.

        - `type: optional "attested_device_actor"`

          default: attested_device_actor

        - `external_client_id: string`

        - `kid_hash: string`

        - `ip_address: optional string or null`

        - `user_agent: optional string or null`

    - `grant_type: string`

      The type of capability grant

    - `role_id: string`

      Tagged ID of the role

    - `id: optional string`

      Unique identifier for the activity e.g. 'activity_abcd1234'

    - `created_at: optional string`

      When this activity occurred.

      format: date-time

    - `organization_id: optional string or null`

      Organization ID this activity is associated with

    - `organization_uuid: optional string or null`

      Organization UUID where the activity occurred. Null when the activity is not tied to an organization (for example, login and logout events or calls to the Compliance API).

  - `RbacRolePermissionAdded object`

    A permission was added to an RBAC custom role.

    A request records one activity per permission it asks to add, including any
    the role already had, so a retry still leaves a complete audit record.

    - `type: optional "rbac_role_permission_added"`

      default: rbac_role_permission_added

    - `action: string`

      Action permitted on the resource

    - `actor: APIActor or UserActor or UnauthenticatedUserActor or 9 more`

      - `APIActor object`

        - `type: optional "api_actor"`

          default: api_actor

        - `api_key_id: string`

        - `ip_address: string`

        - `user_agent: string`

      - `UserActor object`

        - `type: optional "user_actor"`

          default: user_actor

        - `email_address: string`

          format: email

        - `ip_address: string`

        - `user_agent: string`

        - `user_id: string`

      - `UnauthenticatedUserActor object`

        - `type: optional "unauthenticated_user_actor"`

          default: unauthenticated_user_actor

        - `ip_address: string`

        - `user_agent: string`

        - `unauthenticated_email_address: optional string or null`

          format: email

      - `AnthropicActor object`

        - `type: optional "anthropic_actor"`

          default: anthropic_actor

        - `email_address: optional string or null`

          format: email

      - `SystemActor object`

        Automated background processing performed by Anthropic systems, acting
        without a user or customer credential.

        - `type: optional "system_actor"`

          default: system_actor

        - `service: optional string or null`

          Name of the automated process that performed the action, when known.

      - `AgentActor object`

        An agent acting under its own identity rather than a user's.

        - `type: optional "agent_actor"`

          default: agent_actor

        - `agent_id: string`

          The agent's ID, such as "cagt_01HX...".

      - `AdminAPIKeyActor object`

        - `type: optional "admin_api_key_actor"`

          default: admin_api_key_actor

        - `admin_api_key_id: string`

        - `ip_address: string`

        - `user_agent: string`

      - `ServiceAccountActor object`

        - `type: optional "service_account_actor"`

          default: service_account_actor

        - `ip_address: string`

        - `service_account_id: string`

        - `user_agent: string`

      - `ScimDirectorySyncActor object`

        - `type: optional "scim_directory_sync_actor"`

          default: scim_directory_sync_actor

        - `directory_id: string`

        - `workos_event_id: string`

        - `idp_connection_type: optional string or null`

      - `FederatedIdentityActor object`

        A federated external workload authenticated via a verified OIDC token.

        Carries the verified issuer, subject, and audience claims from the
        presented JWT.

        - `type: optional "federated_identity_actor"`

          default: federated_identity_actor

        - `issuer: string`

        - `subject: string`

        - `audience: optional array of string`

        - `ip_address: optional string or null`

        - `user_agent: optional string or null`

      - `FederatedActor object`

        An external identity asserted by a trusted provider — a cloud-provider
        gateway or a customer-registered federation issuer — acting without an
        Anthropic-provisioned account or service account.

        - `type: optional "federated_actor"`

          default: federated_actor

        - `provider: Aws or Azure or Gcp or Oidc`

          - `Aws object`

            Asserting party: the AWS account the organization is bound to.

            - `type: optional "aws"`

              default: aws

            - `account_id: string`

            - `signed_principal: string`

              The AWS-signed ARN of the IAM principal that requested the token.

          - `Azure object`

            Asserting party: the Azure subscription the organization is bound to.

            - `type: optional "azure"`

              default: azure

            - `subscription_id: string`

          - `Gcp object`

            Asserting party: the GCP project the organization is bound to.

            - `type: optional "gcp"`

              default: gcp

            - `project_number: string`

          - `Oidc object`

            Asserting party: a customer-registered OIDC federation issuer.

            - `type: optional "oidc"`

              default: oidc

            - `issuer: optional string or null`

              The federation issuer's URL. Null when the presented credential failed verification.

        - `ip_address: optional string or null`

        - `subject: optional string or null`

          The provider's verified identifier for the caller; its form depends on the provider.

        - `user_agent: optional string or null`

      - `AttestedDeviceActor object`

        An attested mobile device authenticated via Apple App Attest.

        - `type: optional "attested_device_actor"`

          default: attested_device_actor

        - `external_client_id: string`

        - `kid_hash: string`

        - `ip_address: optional string or null`

        - `user_agent: optional string or null`

    - `resource_id: string`

      ID of the resource

    - `resource_type: string`

      Type of resource the permission applies to

    - `role_id: string`

      Tagged ID of the role

    - `id: optional string`

      Unique identifier for the activity e.g. 'activity_abcd1234'

    - `created_at: optional string`

      When this activity occurred.

      format: date-time

    - `organization_id: optional string or null`

      Organization ID this activity is associated with

    - `organization_uuid: optional string or null`

      Organization UUID where the activity occurred. Null when the activity is not tied to an organization (for example, login and logout events or calls to the Compliance API).

  - `RbacRolePermissionRemoved object`

    A permission was removed from an RBAC custom role.

    A request records one activity per permission it asks to remove, including
    any the role already lacked, so a retry still leaves a complete audit
    record.

    - `type: optional "rbac_role_permission_removed"`

      default: rbac_role_permission_removed

    - `action: string`

      Action that was permitted on the resource

    - `actor: APIActor or UserActor or UnauthenticatedUserActor or 9 more`

      - `APIActor object`

        - `type: optional "api_actor"`

          default: api_actor

        - `api_key_id: string`

        - `ip_address: string`

        - `user_agent: string`

      - `UserActor object`

        - `type: optional "user_actor"`

          default: user_actor

        - `email_address: string`

          format: email

        - `ip_address: string`

        - `user_agent: string`

        - `user_id: string`

      - `UnauthenticatedUserActor object`

        - `type: optional "unauthenticated_user_actor"`

          default: unauthenticated_user_actor

        - `ip_address: string`

        - `user_agent: string`

        - `unauthenticated_email_address: optional string or null`

          format: email

      - `AnthropicActor object`

        - `type: optional "anthropic_actor"`

          default: anthropic_actor

        - `email_address: optional string or null`

          format: email

      - `SystemActor object`

        Automated background processing performed by Anthropic systems, acting
        without a user or customer credential.

        - `type: optional "system_actor"`

          default: system_actor

        - `service: optional string or null`

          Name of the automated process that performed the action, when known.

      - `AgentActor object`

        An agent acting under its own identity rather than a user's.

        - `type: optional "agent_actor"`

          default: agent_actor

        - `agent_id: string`

          The agent's ID, such as "cagt_01HX...".

      - `AdminAPIKeyActor object`

        - `type: optional "admin_api_key_actor"`

          default: admin_api_key_actor

        - `admin_api_key_id: string`

        - `ip_address: string`

        - `user_agent: string`

      - `ServiceAccountActor object`

        - `type: optional "service_account_actor"`

          default: service_account_actor

        - `ip_address: string`

        - `service_account_id: string`

        - `user_agent: string`

      - `ScimDirectorySyncActor object`

        - `type: optional "scim_directory_sync_actor"`

          default: scim_directory_sync_actor

        - `directory_id: string`

        - `workos_event_id: string`

        - `idp_connection_type: optional string or null`

      - `FederatedIdentityActor object`

        A federated external workload authenticated via a verified OIDC token.

        Carries the verified issuer, subject, and audience claims from the
        presented JWT.

        - `type: optional "federated_identity_actor"`

          default: federated_identity_actor

        - `issuer: string`

        - `subject: string`

        - `audience: optional array of string`

        - `ip_address: optional string or null`

        - `user_agent: optional string or null`

      - `FederatedActor object`

        An external identity asserted by a trusted provider — a cloud-provider
        gateway or a customer-registered federation issuer — acting without an
        Anthropic-provisioned account or service account.

        - `type: optional "federated_actor"`

          default: federated_actor

        - `provider: Aws or Azure or Gcp or Oidc`

          - `Aws object`

            Asserting party: the AWS account the organization is bound to.

            - `type: optional "aws"`

              default: aws

            - `account_id: string`

            - `signed_principal: string`

              The AWS-signed ARN of the IAM principal that requested the token.

          - `Azure object`

            Asserting party: the Azure subscription the organization is bound to.

            - `type: optional "azure"`

              default: azure

            - `subscription_id: string`

          - `Gcp object`

            Asserting party: the GCP project the organization is bound to.

            - `type: optional "gcp"`

              default: gcp

            - `project_number: string`

          - `Oidc object`

            Asserting party: a customer-registered OIDC federation issuer.

            - `type: optional "oidc"`

              default: oidc

            - `issuer: optional string or null`

              The federation issuer's URL. Null when the presented credential failed verification.

        - `ip_address: optional string or null`

        - `subject: optional string or null`

          The provider's verified identifier for the caller; its form depends on the provider.

        - `user_agent: optional string or null`

      - `AttestedDeviceActor object`

        An attested mobile device authenticated via Apple App Attest.

        - `type: optional "attested_device_actor"`

          default: attested_device_actor

        - `external_client_id: string`

        - `kid_hash: string`

        - `ip_address: optional string or null`

        - `user_agent: optional string or null`

    - `resource_id: string`

      ID of the resource

    - `resource_type: string`

      Type of resource the permission applied to

    - `role_id: string`

      Tagged ID of the role

    - `id: optional string`

      Unique identifier for the activity e.g. 'activity_abcd1234'

    - `created_at: optional string`

      When this activity occurred.

      format: date-time

    - `organization_id: optional string or null`

      Organization ID this activity is associated with

    - `organization_uuid: optional string or null`

      Organization UUID where the activity occurred. Null when the activity is not tied to an organization (for example, login and logout events or calls to the Compliance API).

  - `RbacRoleUnassigned object`

    Admin unassigned an RBAC custom role from a principal.

    - `type: optional "rbac_role_unassigned"`

      default: rbac_role_unassigned

    - `actor: APIActor or UserActor or UnauthenticatedUserActor or 9 more`

      - `APIActor object`

        - `type: optional "api_actor"`

          default: api_actor

        - `api_key_id: string`

        - `ip_address: string`

        - `user_agent: string`

      - `UserActor object`

        - `type: optional "user_actor"`

          default: user_actor

        - `email_address: string`

          format: email

        - `ip_address: string`

        - `user_agent: string`

        - `user_id: string`

      - `UnauthenticatedUserActor object`

        - `type: optional "unauthenticated_user_actor"`

          default: unauthenticated_user_actor

        - `ip_address: string`

        - `user_agent: string`

        - `unauthenticated_email_address: optional string or null`

          format: email

      - `AnthropicActor object`

        - `type: optional "anthropic_actor"`

          default: anthropic_actor

        - `email_address: optional string or null`

          format: email

      - `SystemActor object`

        Automated background processing performed by Anthropic systems, acting
        without a user or customer credential.

        - `type: optional "system_actor"`

          default: system_actor

        - `service: optional string or null`

          Name of the automated process that performed the action, when known.

      - `AgentActor object`

        An agent acting under its own identity rather than a user's.

        - `type: optional "agent_actor"`

          default: agent_actor

        - `agent_id: string`

          The agent's ID, such as "cagt_01HX...".

      - `AdminAPIKeyActor object`

        - `type: optional "admin_api_key_actor"`

          default: admin_api_key_actor

        - `admin_api_key_id: string`

        - `ip_address: string`

        - `user_agent: string`

      - `ServiceAccountActor object`

        - `type: optional "service_account_actor"`

          default: service_account_actor

        - `ip_address: string`

        - `service_account_id: string`

        - `user_agent: string`

      - `ScimDirectorySyncActor object`

        - `type: optional "scim_directory_sync_actor"`

          default: scim_directory_sync_actor

        - `directory_id: string`

        - `workos_event_id: string`

        - `idp_connection_type: optional string or null`

      - `FederatedIdentityActor object`

        A federated external workload authenticated via a verified OIDC token.

        Carries the verified issuer, subject, and audience claims from the
        presented JWT.

        - `type: optional "federated_identity_actor"`

          default: federated_identity_actor

        - `issuer: string`

        - `subject: string`

        - `audience: optional array of string`

        - `ip_address: optional string or null`

        - `user_agent: optional string or null`

      - `FederatedActor object`

        An external identity asserted by a trusted provider — a cloud-provider
        gateway or a customer-registered federation issuer — acting without an
        Anthropic-provisioned account or service account.

        - `type: optional "federated_actor"`

          default: federated_actor

        - `provider: Aws or Azure or Gcp or Oidc`

          - `Aws object`

            Asserting party: the AWS account the organization is bound to.

            - `type: optional "aws"`

              default: aws

            - `account_id: string`

            - `signed_principal: string`

              The AWS-signed ARN of the IAM principal that requested the token.

          - `Azure object`

            Asserting party: the Azure subscription the organization is bound to.

            - `type: optional "azure"`

              default: azure

            - `subscription_id: string`

          - `Gcp object`

            Asserting party: the GCP project the organization is bound to.

            - `type: optional "gcp"`

              default: gcp

            - `project_number: string`

          - `Oidc object`

            Asserting party: a customer-registered OIDC federation issuer.

            - `type: optional "oidc"`

              default: oidc

            - `issuer: optional string or null`

              The federation issuer's URL. Null when the presented credential failed verification.

        - `ip_address: optional string or null`

        - `subject: optional string or null`

          The provider's verified identifier for the caller; its form depends on the provider.

        - `user_agent: optional string or null`

      - `AttestedDeviceActor object`

        An attested mobile device authenticated via Apple App Attest.

        - `type: optional "attested_device_actor"`

          default: attested_device_actor

        - `external_client_id: string`

        - `kid_hash: string`

        - `ip_address: optional string or null`

        - `user_agent: optional string or null`

    - `principal_id: string`

      Tagged ID of the principal

    - `principal_type: string`

      Type of principal: account, group, or service_account

    - `role_id: string`

      Tagged ID of the role

    - `id: optional string`

      Unique identifier for the activity e.g. 'activity_abcd1234'

    - `created_at: optional string`

      When this activity occurred.

      format: date-time

    - `organization_id: optional string or null`

      Organization ID this activity is associated with

    - `organization_uuid: optional string or null`

      Organization UUID where the activity occurred. Null when the activity is not tied to an organization (for example, login and logout events or calls to the Compliance API).

  - `RbacRoleUpdated object`

    Admin updated an RBAC custom role.

    - `type: optional "rbac_role_updated"`

      default: rbac_role_updated

    - `actor: APIActor or UserActor or UnauthenticatedUserActor or 9 more`

      - `APIActor object`

        - `type: optional "api_actor"`

          default: api_actor

        - `api_key_id: string`

        - `ip_address: string`

        - `user_agent: string`

      - `UserActor object`

        - `type: optional "user_actor"`

          default: user_actor

        - `email_address: string`

          format: email

        - `ip_address: string`

        - `user_agent: string`

        - `user_id: string`

      - `UnauthenticatedUserActor object`

        - `type: optional "unauthenticated_user_actor"`

          default: unauthenticated_user_actor

        - `ip_address: string`

        - `user_agent: string`

        - `unauthenticated_email_address: optional string or null`

          format: email

      - `AnthropicActor object`

        - `type: optional "anthropic_actor"`

          default: anthropic_actor

        - `email_address: optional string or null`

          format: email

      - `SystemActor object`

        Automated background processing performed by Anthropic systems, acting
        without a user or customer credential.

        - `type: optional "system_actor"`

          default: system_actor

        - `service: optional string or null`

          Name of the automated process that performed the action, when known.

      - `AgentActor object`

        An agent acting under its own identity rather than a user's.

        - `type: optional "agent_actor"`

          default: agent_actor

        - `agent_id: string`

          The agent's ID, such as "cagt_01HX...".

      - `AdminAPIKeyActor object`

        - `type: optional "admin_api_key_actor"`

          default: admin_api_key_actor

        - `admin_api_key_id: string`

        - `ip_address: string`

        - `user_agent: string`

      - `ServiceAccountActor object`

        - `type: optional "service_account_actor"`

          default: service_account_actor

        - `ip_address: string`

        - `service_account_id: string`

        - `user_agent: string`

      - `ScimDirectorySyncActor object`

        - `type: optional "scim_directory_sync_actor"`

          default: scim_directory_sync_actor

        - `directory_id: string`

        - `workos_event_id: string`

        - `idp_connection_type: optional string or null`

      - `FederatedIdentityActor object`

        A federated external workload authenticated via a verified OIDC token.

        Carries the verified issuer, subject, and audience claims from the
        presented JWT.

        - `type: optional "federated_identity_actor"`

          default: federated_identity_actor

        - `issuer: string`

        - `subject: string`

        - `audience: optional array of string`

        - `ip_address: optional string or null`

        - `user_agent: optional string or null`

      - `FederatedActor object`

        An external identity asserted by a trusted provider — a cloud-provider
        gateway or a customer-registered federation issuer — acting without an
        Anthropic-provisioned account or service account.

        - `type: optional "federated_actor"`

          default: federated_actor

        - `provider: Aws or Azure or Gcp or Oidc`

          - `Aws object`

            Asserting party: the AWS account the organization is bound to.

            - `type: optional "aws"`

              default: aws

            - `account_id: string`

            - `signed_principal: string`

              The AWS-signed ARN of the IAM principal that requested the token.

          - `Azure object`

            Asserting party: the Azure subscription the organization is bound to.

            - `type: optional "azure"`

              default: azure

            - `subscription_id: string`

          - `Gcp object`

            Asserting party: the GCP project the organization is bound to.

            - `type: optional "gcp"`

              default: gcp

            - `project_number: string`

          - `Oidc object`

            Asserting party: a customer-registered OIDC federation issuer.

            - `type: optional "oidc"`

              default: oidc

            - `issuer: optional string or null`

              The federation issuer's URL. Null when the presented credential failed verification.

        - `ip_address: optional string or null`

        - `subject: optional string or null`

          The provider's verified identifier for the caller; its form depends on the provider.

        - `user_agent: optional string or null`

      - `AttestedDeviceActor object`

        An attested mobile device authenticated via Apple App Attest.

        - `type: optional "attested_device_actor"`

          default: attested_device_actor

        - `external_client_id: string`

        - `kid_hash: string`

        - `ip_address: optional string or null`

        - `user_agent: optional string or null`

    - `role_id: string`

      Tagged ID of the updated role

    - `id: optional string`

      Unique identifier for the activity e.g. 'activity_abcd1234'

    - `created_at: optional string`

      When this activity occurred.

      format: date-time

    - `organization_id: optional string or null`

      Organization ID this activity is associated with

    - `organization_uuid: optional string or null`

      Organization UUID where the activity occurred. Null when the activity is not tied to an organization (for example, login and logout events or calls to the Compliance API).

  - `RoleAssignmentGranted object`

    Role assignment was granted.

    - `type: optional "role_assignment_granted"`

      default: role_assignment_granted

    - `actor: APIActor or UserActor or UnauthenticatedUserActor or 9 more`

      - `APIActor object`

        - `type: optional "api_actor"`

          default: api_actor

        - `api_key_id: string`

        - `ip_address: string`

        - `user_agent: string`

      - `UserActor object`

        - `type: optional "user_actor"`

          default: user_actor

        - `email_address: string`

          format: email

        - `ip_address: string`

        - `user_agent: string`

        - `user_id: string`

      - `UnauthenticatedUserActor object`

        - `type: optional "unauthenticated_user_actor"`

          default: unauthenticated_user_actor

        - `ip_address: string`

        - `user_agent: string`

        - `unauthenticated_email_address: optional string or null`

          format: email

      - `AnthropicActor object`

        - `type: optional "anthropic_actor"`

          default: anthropic_actor

        - `email_address: optional string or null`

          format: email

      - `SystemActor object`

        Automated background processing performed by Anthropic systems, acting
        without a user or customer credential.

        - `type: optional "system_actor"`

          default: system_actor

        - `service: optional string or null`

          Name of the automated process that performed the action, when known.

      - `AgentActor object`

        An agent acting under its own identity rather than a user's.

        - `type: optional "agent_actor"`

          default: agent_actor

        - `agent_id: string`

          The agent's ID, such as "cagt_01HX...".

      - `AdminAPIKeyActor object`

        - `type: optional "admin_api_key_actor"`

          default: admin_api_key_actor

        - `admin_api_key_id: string`

        - `ip_address: string`

        - `user_agent: string`

      - `ServiceAccountActor object`

        - `type: optional "service_account_actor"`

          default: service_account_actor

        - `ip_address: string`

        - `service_account_id: string`

        - `user_agent: string`

      - `ScimDirectorySyncActor object`

        - `type: optional "scim_directory_sync_actor"`

          default: scim_directory_sync_actor

        - `directory_id: string`

        - `workos_event_id: string`

        - `idp_connection_type: optional string or null`

      - `FederatedIdentityActor object`

        A federated external workload authenticated via a verified OIDC token.

        Carries the verified issuer, subject, and audience claims from the
        presented JWT.

        - `type: optional "federated_identity_actor"`

          default: federated_identity_actor

        - `issuer: string`

        - `subject: string`

        - `audience: optional array of string`

        - `ip_address: optional string or null`

        - `user_agent: optional string or null`

      - `FederatedActor object`

        An external identity asserted by a trusted provider — a cloud-provider
        gateway or a customer-registered federation issuer — acting without an
        Anthropic-provisioned account or service account.

        - `type: optional "federated_actor"`

          default: federated_actor

        - `provider: Aws or Azure or Gcp or Oidc`

          - `Aws object`

            Asserting party: the AWS account the organization is bound to.

            - `type: optional "aws"`

              default: aws

            - `account_id: string`

            - `signed_principal: string`

              The AWS-signed ARN of the IAM principal that requested the token.

          - `Azure object`

            Asserting party: the Azure subscription the organization is bound to.

            - `type: optional "azure"`

              default: azure

            - `subscription_id: string`

          - `Gcp object`

            Asserting party: the GCP project the organization is bound to.

            - `type: optional "gcp"`

              default: gcp

            - `project_number: string`

          - `Oidc object`

            Asserting party: a customer-registered OIDC federation issuer.

            - `type: optional "oidc"`

              default: oidc

            - `issuer: optional string or null`

              The federation issuer's URL. Null when the presented credential failed verification.

        - `ip_address: optional string or null`

        - `subject: optional string or null`

          The provider's verified identifier for the caller; its form depends on the provider.

        - `user_agent: optional string or null`

      - `AttestedDeviceActor object`

        An attested mobile device authenticated via Apple App Attest.

        - `type: optional "attested_device_actor"`

          default: attested_device_actor

        - `external_client_id: string`

        - `kid_hash: string`

        - `ip_address: optional string or null`

        - `user_agent: optional string or null`

    - `id: optional string`

      Unique identifier for the activity e.g. 'activity_abcd1234'

    - `basis: optional string or null`

      Why the role was granted automatically rather than by someone sharing the resource. For example, "meeting_invitee" is a person invited to a meeting, where the project holds that meeting's Claude Meetings notes, "meeting_owner" is the member for whom such a project was created, "meeting_sender" is the member whose request or Auto-join setting created such a project for someone else, and "desktop_project_move" is the owner of a local project that Claude Desktop moved to their Claude account as a private project. Absent otherwise, for example on a direct share or for the owner of any other new project. Automatic grants recorded before this field existed (September 2026), and moves recorded before this value existed (November 2026), also omit it.

    - `created_at: optional string`

      When this activity occurred.

      format: date-time

    - `organization_id: optional string or null`

      Organization ID this activity is associated with

    - `organization_uuid: optional string or null`

      Organization UUID where the activity occurred. Null when the activity is not tied to an organization (for example, login and logout events or calls to the Compliance API).

    - `resource_id: optional string or null`

      ID of the resource the role is on.

    - `resource_type: optional string or null`

      What kind of resource the role is on, for example "chat_project", "skill", or "plugin".

    - `role: optional string or null`

      The role that was granted, for example "skill:viewer" or "plugin:viewer".

    - `target_email: optional string or null`

      Email address of the person who received the role when they are an invitee identified by email address or an account outside the organization; absent or null for members and groups.

    - `target_id: optional string or null`

      ID of the grantee: a user ID for a member or for an account outside the organization, a group ID for a group, the organization ID for an organization-wide grant, or an opaque "email:" key for an invitee identified only by email address.

    - `target_type: optional string or null`

      What kind of grantee received the role, for example "organization_member", "group", "organization", "account" (an account outside the organization), or "email" (an invitee identified by email address).

  - `RoleAssignmentRevoked object`

    Role assignment was revoked.

    - `type: optional "role_assignment_revoked"`

      default: role_assignment_revoked

    - `actor: APIActor or UserActor or UnauthenticatedUserActor or 9 more`

      - `APIActor object`

        - `type: optional "api_actor"`

          default: api_actor

        - `api_key_id: string`

        - `ip_address: string`

        - `user_agent: string`

      - `UserActor object`

        - `type: optional "user_actor"`

          default: user_actor

        - `email_address: string`

          format: email

        - `ip_address: string`

        - `user_agent: string`

        - `user_id: string`

      - `UnauthenticatedUserActor object`

        - `type: optional "unauthenticated_user_actor"`

          default: unauthenticated_user_actor

        - `ip_address: string`

        - `user_agent: string`

        - `unauthenticated_email_address: optional string or null`

          format: email

      - `AnthropicActor object`

        - `type: optional "anthropic_actor"`

          default: anthropic_actor

        - `email_address: optional string or null`

          format: email

      - `SystemActor object`

        Automated background processing performed by Anthropic systems, acting
        without a user or customer credential.

        - `type: optional "system_actor"`

          default: system_actor

        - `service: optional string or null`

          Name of the automated process that performed the action, when known.

      - `AgentActor object`

        An agent acting under its own identity rather than a user's.

        - `type: optional "agent_actor"`

          default: agent_actor

        - `agent_id: string`

          The agent's ID, such as "cagt_01HX...".

      - `AdminAPIKeyActor object`

        - `type: optional "admin_api_key_actor"`

          default: admin_api_key_actor

        - `admin_api_key_id: string`

        - `ip_address: string`

        - `user_agent: string`

      - `ServiceAccountActor object`

        - `type: optional "service_account_actor"`

          default: service_account_actor

        - `ip_address: string`

        - `service_account_id: string`

        - `user_agent: string`

      - `ScimDirectorySyncActor object`

        - `type: optional "scim_directory_sync_actor"`

          default: scim_directory_sync_actor

        - `directory_id: string`

        - `workos_event_id: string`

        - `idp_connection_type: optional string or null`

      - `FederatedIdentityActor object`

        A federated external workload authenticated via a verified OIDC token.

        Carries the verified issuer, subject, and audience claims from the
        presented JWT.

        - `type: optional "federated_identity_actor"`

          default: federated_identity_actor

        - `issuer: string`

        - `subject: string`

        - `audience: optional array of string`

        - `ip_address: optional string or null`

        - `user_agent: optional string or null`

      - `FederatedActor object`

        An external identity asserted by a trusted provider — a cloud-provider
        gateway or a customer-registered federation issuer — acting without an
        Anthropic-provisioned account or service account.

        - `type: optional "federated_actor"`

          default: federated_actor

        - `provider: Aws or Azure or Gcp or Oidc`

          - `Aws object`

            Asserting party: the AWS account the organization is bound to.

            - `type: optional "aws"`

              default: aws

            - `account_id: string`

            - `signed_principal: string`

              The AWS-signed ARN of the IAM principal that requested the token.

          - `Azure object`

            Asserting party: the Azure subscription the organization is bound to.

            - `type: optional "azure"`

              default: azure

            - `subscription_id: string`

          - `Gcp object`

            Asserting party: the GCP project the organization is bound to.

            - `type: optional "gcp"`

              default: gcp

            - `project_number: string`

          - `Oidc object`

            Asserting party: a customer-registered OIDC federation issuer.

            - `type: optional "oidc"`

              default: oidc

            - `issuer: optional string or null`

              The federation issuer's URL. Null when the presented credential failed verification.

        - `ip_address: optional string or null`

        - `subject: optional string or null`

          The provider's verified identifier for the caller; its form depends on the provider.

        - `user_agent: optional string or null`

      - `AttestedDeviceActor object`

        An attested mobile device authenticated via Apple App Attest.

        - `type: optional "attested_device_actor"`

          default: attested_device_actor

        - `external_client_id: string`

        - `kid_hash: string`

        - `ip_address: optional string or null`

        - `user_agent: optional string or null`

    - `id: optional string`

      Unique identifier for the activity e.g. 'activity_abcd1234'

    - `created_at: optional string`

      When this activity occurred.

      format: date-time

    - `organization_id: optional string or null`

      Organization ID this activity is associated with

    - `organization_uuid: optional string or null`

      Organization UUID where the activity occurred. Null when the activity is not tied to an organization (for example, login and logout events or calls to the Compliance API).

    - `resource_id: optional string or null`

      ID of the resource the role was on.

    - `resource_type: optional string or null`

      What kind of resource the role was on, for example "chat_project", "skill", or "plugin".

    - `role: optional string or null`

      The role that was revoked, for example "skill:viewer" or "plugin:viewer".

    - `target_email: optional string or null`

      Email address of the person who held the role when they are an invitee identified by email address or an account outside the organization; absent or null for members and groups.

    - `target_id: optional string or null`

      ID of the grantee that held the role: a user ID for a member or for an account outside the organization, a group ID for a group, the organization ID for an organization-wide grant, or an opaque "email:" key for an invitee identified only by email address.

    - `target_type: optional string or null`

      What kind of grantee held the role, for example "organization_member", "group", "organization", "account" (an account outside the organization), or "email" (an invitee identified by email address).

  - `SSOLoginFailed object`

    An SSO sign-in attempt failed.

    - `type: optional "sso_login_failed"`

      default: sso_login_failed

    - `actor: APIActor or UserActor or UnauthenticatedUserActor or 9 more`

      - `APIActor object`

        - `type: optional "api_actor"`

          default: api_actor

        - `api_key_id: string`

        - `ip_address: string`

        - `user_agent: string`

      - `UserActor object`

        - `type: optional "user_actor"`

          default: user_actor

        - `email_address: string`

          format: email

        - `ip_address: string`

        - `user_agent: string`

        - `user_id: string`

      - `UnauthenticatedUserActor object`

        - `type: optional "unauthenticated_user_actor"`

          default: unauthenticated_user_actor

        - `ip_address: string`

        - `user_agent: string`

        - `unauthenticated_email_address: optional string or null`

          format: email

      - `AnthropicActor object`

        - `type: optional "anthropic_actor"`

          default: anthropic_actor

        - `email_address: optional string or null`

          format: email

      - `SystemActor object`

        Automated background processing performed by Anthropic systems, acting
        without a user or customer credential.

        - `type: optional "system_actor"`

          default: system_actor

        - `service: optional string or null`

          Name of the automated process that performed the action, when known.

      - `AgentActor object`

        An agent acting under its own identity rather than a user's.

        - `type: optional "agent_actor"`

          default: agent_actor

        - `agent_id: string`

          The agent's ID, such as "cagt_01HX...".

      - `AdminAPIKeyActor object`

        - `type: optional "admin_api_key_actor"`

          default: admin_api_key_actor

        - `admin_api_key_id: string`

        - `ip_address: string`

        - `user_agent: string`

      - `ServiceAccountActor object`

        - `type: optional "service_account_actor"`

          default: service_account_actor

        - `ip_address: string`

        - `service_account_id: string`

        - `user_agent: string`

      - `ScimDirectorySyncActor object`

        - `type: optional "scim_directory_sync_actor"`

          default: scim_directory_sync_actor

        - `directory_id: string`

        - `workos_event_id: string`

        - `idp_connection_type: optional string or null`

      - `FederatedIdentityActor object`

        A federated external workload authenticated via a verified OIDC token.

        Carries the verified issuer, subject, and audience claims from the
        presented JWT.

        - `type: optional "federated_identity_actor"`

          default: federated_identity_actor

        - `issuer: string`

        - `subject: string`

        - `audience: optional array of string`

        - `ip_address: optional string or null`

        - `user_agent: optional string or null`

      - `FederatedActor object`

        An external identity asserted by a trusted provider — a cloud-provider
        gateway or a customer-registered federation issuer — acting without an
        Anthropic-provisioned account or service account.

        - `type: optional "federated_actor"`

          default: federated_actor

        - `provider: Aws or Azure or Gcp or Oidc`

          - `Aws object`

            Asserting party: the AWS account the organization is bound to.

            - `type: optional "aws"`

              default: aws

            - `account_id: string`

            - `signed_principal: string`

              The AWS-signed ARN of the IAM principal that requested the token.

          - `Azure object`

            Asserting party: the Azure subscription the organization is bound to.

            - `type: optional "azure"`

              default: azure

            - `subscription_id: string`

          - `Gcp object`

            Asserting party: the GCP project the organization is bound to.

            - `type: optional "gcp"`

              default: gcp

            - `project_number: string`

          - `Oidc object`

            Asserting party: a customer-registered OIDC federation issuer.

            - `type: optional "oidc"`

              default: oidc

            - `issuer: optional string or null`

              The federation issuer's URL. Null when the presented credential failed verification.

        - `ip_address: optional string or null`

        - `subject: optional string or null`

          The provider's verified identifier for the caller; its form depends on the provider.

        - `user_agent: optional string or null`

      - `AttestedDeviceActor object`

        An attested mobile device authenticated via Apple App Attest.

        - `type: optional "attested_device_actor"`

          default: attested_device_actor

        - `external_client_id: string`

        - `kid_hash: string`

        - `ip_address: optional string or null`

        - `user_agent: optional string or null`

    - `id: optional string`

      Unique identifier for the activity e.g. 'activity_abcd1234'

    - `created_at: optional string`

      When this activity occurred.

      format: date-time

    - `idp_connection_id: optional string or null`

      Identifies the identity provider connection the sign-in came through. `null` or absent when the sign-in was not matched to one of the parent organization's identity provider connections. Absent on activities recorded before this field was introduced.

    - `organization_id: optional string or null`

      Organization ID this activity is associated with

    - `organization_uuid: optional string or null`

      Organization UUID where the activity occurred. Null when the activity is not tied to an organization (for example, login and logout events or calls to the Compliance API).

  - `SSOLoginInitiated object`

    A user started an SSO sign-in flow.

    - `type: optional "sso_login_initiated"`

      default: sso_login_initiated

    - `actor: APIActor or UserActor or UnauthenticatedUserActor or 9 more`

      - `APIActor object`

        - `type: optional "api_actor"`

          default: api_actor

        - `api_key_id: string`

        - `ip_address: string`

        - `user_agent: string`

      - `UserActor object`

        - `type: optional "user_actor"`

          default: user_actor

        - `email_address: string`

          format: email

        - `ip_address: string`

        - `user_agent: string`

        - `user_id: string`

      - `UnauthenticatedUserActor object`

        - `type: optional "unauthenticated_user_actor"`

          default: unauthenticated_user_actor

        - `ip_address: string`

        - `user_agent: string`

        - `unauthenticated_email_address: optional string or null`

          format: email

      - `AnthropicActor object`

        - `type: optional "anthropic_actor"`

          default: anthropic_actor

        - `email_address: optional string or null`

          format: email

      - `SystemActor object`

        Automated background processing performed by Anthropic systems, acting
        without a user or customer credential.

        - `type: optional "system_actor"`

          default: system_actor

        - `service: optional string or null`

          Name of the automated process that performed the action, when known.

      - `AgentActor object`

        An agent acting under its own identity rather than a user's.

        - `type: optional "agent_actor"`

          default: agent_actor

        - `agent_id: string`

          The agent's ID, such as "cagt_01HX...".

      - `AdminAPIKeyActor object`

        - `type: optional "admin_api_key_actor"`

          default: admin_api_key_actor

        - `admin_api_key_id: string`

        - `ip_address: string`

        - `user_agent: string`

      - `ServiceAccountActor object`

        - `type: optional "service_account_actor"`

          default: service_account_actor

        - `ip_address: string`

        - `service_account_id: string`

        - `user_agent: string`

      - `ScimDirectorySyncActor object`

        - `type: optional "scim_directory_sync_actor"`

          default: scim_directory_sync_actor

        - `directory_id: string`

        - `workos_event_id: string`

        - `idp_connection_type: optional string or null`

      - `FederatedIdentityActor object`

        A federated external workload authenticated via a verified OIDC token.

        Carries the verified issuer, subject, and audience claims from the
        presented JWT.

        - `type: optional "federated_identity_actor"`

          default: federated_identity_actor

        - `issuer: string`

        - `subject: string`

        - `audience: optional array of string`

        - `ip_address: optional string or null`

        - `user_agent: optional string or null`

      - `FederatedActor object`

        An external identity asserted by a trusted provider — a cloud-provider
        gateway or a customer-registered federation issuer — acting without an
        Anthropic-provisioned account or service account.

        - `type: optional "federated_actor"`

          default: federated_actor

        - `provider: Aws or Azure or Gcp or Oidc`

          - `Aws object`

            Asserting party: the AWS account the organization is bound to.

            - `type: optional "aws"`

              default: aws

            - `account_id: string`

            - `signed_principal: string`

              The AWS-signed ARN of the IAM principal that requested the token.

          - `Azure object`

            Asserting party: the Azure subscription the organization is bound to.

            - `type: optional "azure"`

              default: azure

            - `subscription_id: string`

          - `Gcp object`

            Asserting party: the GCP project the organization is bound to.

            - `type: optional "gcp"`

              default: gcp

            - `project_number: string`

          - `Oidc object`

            Asserting party: a customer-registered OIDC federation issuer.

            - `type: optional "oidc"`

              default: oidc

            - `issuer: optional string or null`

              The federation issuer's URL. Null when the presented credential failed verification.

        - `ip_address: optional string or null`

        - `subject: optional string or null`

          The provider's verified identifier for the caller; its form depends on the provider.

        - `user_agent: optional string or null`

      - `AttestedDeviceActor object`

        An attested mobile device authenticated via Apple App Attest.

        - `type: optional "attested_device_actor"`

          default: attested_device_actor

        - `external_client_id: string`

        - `kid_hash: string`

        - `ip_address: optional string or null`

        - `user_agent: optional string or null`

    - `id: optional string`

      Unique identifier for the activity e.g. 'activity_abcd1234'

    - `created_at: optional string`

      When this activity occurred.

      format: date-time

    - `idp_connection_id: optional string or null`

      Identifies the identity provider connection the user was sent to. `null` or absent when the user was not sent to a single connection, for example when they choose one on the next page. Absent on activities recorded before this field was introduced.

    - `organization_id: optional string or null`

      Organization ID this activity is associated with

    - `organization_uuid: optional string or null`

      Organization UUID where the activity occurred. Null when the activity is not tied to an organization (for example, login and logout events or calls to the Compliance API).

  - `SSOLoginSucceeded object`

    A user successfully signed in with SSO.

    - `type: optional "sso_login_succeeded"`

      default: sso_login_succeeded

    - `actor: APIActor or UserActor or UnauthenticatedUserActor or 9 more`

      - `APIActor object`

        - `type: optional "api_actor"`

          default: api_actor

        - `api_key_id: string`

        - `ip_address: string`

        - `user_agent: string`

      - `UserActor object`

        - `type: optional "user_actor"`

          default: user_actor

        - `email_address: string`

          format: email

        - `ip_address: string`

        - `user_agent: string`

        - `user_id: string`

      - `UnauthenticatedUserActor object`

        - `type: optional "unauthenticated_user_actor"`

          default: unauthenticated_user_actor

        - `ip_address: string`

        - `user_agent: string`

        - `unauthenticated_email_address: optional string or null`

          format: email

      - `AnthropicActor object`

        - `type: optional "anthropic_actor"`

          default: anthropic_actor

        - `email_address: optional string or null`

          format: email

      - `SystemActor object`

        Automated background processing performed by Anthropic systems, acting
        without a user or customer credential.

        - `type: optional "system_actor"`

          default: system_actor

        - `service: optional string or null`

          Name of the automated process that performed the action, when known.

      - `AgentActor object`

        An agent acting under its own identity rather than a user's.

        - `type: optional "agent_actor"`

          default: agent_actor

        - `agent_id: string`

          The agent's ID, such as "cagt_01HX...".

      - `AdminAPIKeyActor object`

        - `type: optional "admin_api_key_actor"`

          default: admin_api_key_actor

        - `admin_api_key_id: string`

        - `ip_address: string`

        - `user_agent: string`

      - `ServiceAccountActor object`

        - `type: optional "service_account_actor"`

          default: service_account_actor

        - `ip_address: string`

        - `service_account_id: string`

        - `user_agent: string`

      - `ScimDirectorySyncActor object`

        - `type: optional "scim_directory_sync_actor"`

          default: scim_directory_sync_actor

        - `directory_id: string`

        - `workos_event_id: string`

        - `idp_connection_type: optional string or null`

      - `FederatedIdentityActor object`

        A federated external workload authenticated via a verified OIDC token.

        Carries the verified issuer, subject, and audience claims from the
        presented JWT.

        - `type: optional "federated_identity_actor"`

          default: federated_identity_actor

        - `issuer: string`

        - `subject: string`

        - `audience: optional array of string`

        - `ip_address: optional string or null`

        - `user_agent: optional string or null`

      - `FederatedActor object`

        An external identity asserted by a trusted provider — a cloud-provider
        gateway or a customer-registered federation issuer — acting without an
        Anthropic-provisioned account or service account.

        - `type: optional "federated_actor"`

          default: federated_actor

        - `provider: Aws or Azure or Gcp or Oidc`

          - `Aws object`

            Asserting party: the AWS account the organization is bound to.

            - `type: optional "aws"`

              default: aws

            - `account_id: string`

            - `signed_principal: string`

              The AWS-signed ARN of the IAM principal that requested the token.

          - `Azure object`

            Asserting party: the Azure subscription the organization is bound to.

            - `type: optional "azure"`

              default: azure

            - `subscription_id: string`

          - `Gcp object`

            Asserting party: the GCP project the organization is bound to.

            - `type: optional "gcp"`

              default: gcp

            - `project_number: string`

          - `Oidc object`

            Asserting party: a customer-registered OIDC federation issuer.

            - `type: optional "oidc"`

              default: oidc

            - `issuer: optional string or null`

              The federation issuer's URL. Null when the presented credential failed verification.

        - `ip_address: optional string or null`

        - `subject: optional string or null`

          The provider's verified identifier for the caller; its form depends on the provider.

        - `user_agent: optional string or null`

      - `AttestedDeviceActor object`

        An attested mobile device authenticated via Apple App Attest.

        - `type: optional "attested_device_actor"`

          default: attested_device_actor

        - `external_client_id: string`

        - `kid_hash: string`

        - `ip_address: optional string or null`

        - `user_agent: optional string or null`

    - `id: optional string`

      Unique identifier for the activity e.g. 'activity_abcd1234'

    - `auth_method: optional "sso" or "unspecified" or null`

      The method the user used to authenticate. May be absent on activities recorded before this field was introduced.

      - `"sso"`

      - `"unspecified"`

    - `created_at: optional string`

      When this activity occurred.

      format: date-time

    - `idp_connection_id: optional string or null`

      Identifies the identity provider connection the user signed in through. `null` or absent when the sign-in was not matched to one of the parent organization's identity provider connections. Absent on activities recorded before this field was introduced.

    - `mfa_method: optional "not_used" or "unspecified" or null`

      The second authentication factor performed during this login, if any. `null` when the second-factor status is not recorded on this event — for example, when authentication was delegated to an external identity provider and any second factor is not visible to Anthropic, or when this event is one step of a multistep login whose MFA is reported on another activity. May be absent on activities recorded before this field was introduced.

      - `"not_used"`

      - `"unspecified"`

    - `organization_id: optional string or null`

      Organization ID this activity is associated with

    - `organization_uuid: optional string or null`

      Organization UUID where the activity occurred. Null when the activity is not tied to an organization (for example, login and logout events or calls to the Compliance API).

  - `SSOSecondFactorMagicLink object`

    SSO second factor magic link was used.

    - `type: optional "sso_second_factor_magic_link"`

      default: sso_second_factor_magic_link

    - `actor: APIActor or UserActor or UnauthenticatedUserActor or 9 more`

      - `APIActor object`

        - `type: optional "api_actor"`

          default: api_actor

        - `api_key_id: string`

        - `ip_address: string`

        - `user_agent: string`

      - `UserActor object`

        - `type: optional "user_actor"`

          default: user_actor

        - `email_address: string`

          format: email

        - `ip_address: string`

        - `user_agent: string`

        - `user_id: string`

      - `UnauthenticatedUserActor object`

        - `type: optional "unauthenticated_user_actor"`

          default: unauthenticated_user_actor

        - `ip_address: string`

        - `user_agent: string`

        - `unauthenticated_email_address: optional string or null`

          format: email

      - `AnthropicActor object`

        - `type: optional "anthropic_actor"`

          default: anthropic_actor

        - `email_address: optional string or null`

          format: email

      - `SystemActor object`

        Automated background processing performed by Anthropic systems, acting
        without a user or customer credential.

        - `type: optional "system_actor"`

          default: system_actor

        - `service: optional string or null`

          Name of the automated process that performed the action, when known.

      - `AgentActor object`

        An agent acting under its own identity rather than a user's.

        - `type: optional "agent_actor"`

          default: agent_actor

        - `agent_id: string`

          The agent's ID, such as "cagt_01HX...".

      - `AdminAPIKeyActor object`

        - `type: optional "admin_api_key_actor"`

          default: admin_api_key_actor

        - `admin_api_key_id: string`

        - `ip_address: string`

        - `user_agent: string`

      - `ServiceAccountActor object`

        - `type: optional "service_account_actor"`

          default: service_account_actor

        - `ip_address: string`

        - `service_account_id: string`

        - `user_agent: string`

      - `ScimDirectorySyncActor object`

        - `type: optional "scim_directory_sync_actor"`

          default: scim_directory_sync_actor

        - `directory_id: string`

        - `workos_event_id: string`

        - `idp_connection_type: optional string or null`

      - `FederatedIdentityActor object`

        A federated external workload authenticated via a verified OIDC token.

        Carries the verified issuer, subject, and audience claims from the
        presented JWT.

        - `type: optional "federated_identity_actor"`

          default: federated_identity_actor

        - `issuer: string`

        - `subject: string`

        - `audience: optional array of string`

        - `ip_address: optional string or null`

        - `user_agent: optional string or null`

      - `FederatedActor object`

        An external identity asserted by a trusted provider — a cloud-provider
        gateway or a customer-registered federation issuer — acting without an
        Anthropic-provisioned account or service account.

        - `type: optional "federated_actor"`

          default: federated_actor

        - `provider: Aws or Azure or Gcp or Oidc`

          - `Aws object`

            Asserting party: the AWS account the organization is bound to.

            - `type: optional "aws"`

              default: aws

            - `account_id: string`

            - `signed_principal: string`

              The AWS-signed ARN of the IAM principal that requested the token.

          - `Azure object`

            Asserting party: the Azure subscription the organization is bound to.

            - `type: optional "azure"`

              default: azure

            - `subscription_id: string`

          - `Gcp object`

            Asserting party: the GCP project the organization is bound to.

            - `type: optional "gcp"`

              default: gcp

            - `project_number: string`

          - `Oidc object`

            Asserting party: a customer-registered OIDC federation issuer.

            - `type: optional "oidc"`

              default: oidc

            - `issuer: optional string or null`

              The federation issuer's URL. Null when the presented credential failed verification.

        - `ip_address: optional string or null`

        - `subject: optional string or null`

          The provider's verified identifier for the caller; its form depends on the provider.

        - `user_agent: optional string or null`

      - `AttestedDeviceActor object`

        An attested mobile device authenticated via Apple App Attest.

        - `type: optional "attested_device_actor"`

          default: attested_device_actor

        - `external_client_id: string`

        - `kid_hash: string`

        - `ip_address: optional string or null`

        - `user_agent: optional string or null`

    - `id: optional string`

      Unique identifier for the activity e.g. 'activity_abcd1234'

    - `created_at: optional string`

      When this activity occurred.

      format: date-time

    - `organization_id: optional string or null`

      Organization ID this activity is associated with

    - `organization_uuid: optional string or null`

      Organization UUID where the activity occurred. Null when the activity is not tied to an organization (for example, login and logout events or calls to the Compliance API).

  - `ScimUserCreated object`

    A SCIM user was provisioned.

    - `type: optional "scim_user_created"`

      default: scim_user_created

    - `actor: APIActor or UserActor or UnauthenticatedUserActor or 9 more`

      - `APIActor object`

        - `type: optional "api_actor"`

          default: api_actor

        - `api_key_id: string`

        - `ip_address: string`

        - `user_agent: string`

      - `UserActor object`

        - `type: optional "user_actor"`

          default: user_actor

        - `email_address: string`

          format: email

        - `ip_address: string`

        - `user_agent: string`

        - `user_id: string`

      - `UnauthenticatedUserActor object`

        - `type: optional "unauthenticated_user_actor"`

          default: unauthenticated_user_actor

        - `ip_address: string`

        - `user_agent: string`

        - `unauthenticated_email_address: optional string or null`

          format: email

      - `AnthropicActor object`

        - `type: optional "anthropic_actor"`

          default: anthropic_actor

        - `email_address: optional string or null`

          format: email

      - `SystemActor object`

        Automated background processing performed by Anthropic systems, acting
        without a user or customer credential.

        - `type: optional "system_actor"`

          default: system_actor

        - `service: optional string or null`

          Name of the automated process that performed the action, when known.

      - `AgentActor object`

        An agent acting under its own identity rather than a user's.

        - `type: optional "agent_actor"`

          default: agent_actor

        - `agent_id: string`

          The agent's ID, such as "cagt_01HX...".

      - `AdminAPIKeyActor object`

        - `type: optional "admin_api_key_actor"`

          default: admin_api_key_actor

        - `admin_api_key_id: string`

        - `ip_address: string`

        - `user_agent: string`

      - `ServiceAccountActor object`

        - `type: optional "service_account_actor"`

          default: service_account_actor

        - `ip_address: string`

        - `service_account_id: string`

        - `user_agent: string`

      - `ScimDirectorySyncActor object`

        - `type: optional "scim_directory_sync_actor"`

          default: scim_directory_sync_actor

        - `directory_id: string`

        - `workos_event_id: string`

        - `idp_connection_type: optional string or null`

      - `FederatedIdentityActor object`

        A federated external workload authenticated via a verified OIDC token.

        Carries the verified issuer, subject, and audience claims from the
        presented JWT.

        - `type: optional "federated_identity_actor"`

          default: federated_identity_actor

        - `issuer: string`

        - `subject: string`

        - `audience: optional array of string`

        - `ip_address: optional string or null`

        - `user_agent: optional string or null`

      - `FederatedActor object`

        An external identity asserted by a trusted provider — a cloud-provider
        gateway or a customer-registered federation issuer — acting without an
        Anthropic-provisioned account or service account.

        - `type: optional "federated_actor"`

          default: federated_actor

        - `provider: Aws or Azure or Gcp or Oidc`

          - `Aws object`

            Asserting party: the AWS account the organization is bound to.

            - `type: optional "aws"`

              default: aws

            - `account_id: string`

            - `signed_principal: string`

              The AWS-signed ARN of the IAM principal that requested the token.

          - `Azure object`

            Asserting party: the Azure subscription the organization is bound to.

            - `type: optional "azure"`

              default: azure

            - `subscription_id: string`

          - `Gcp object`

            Asserting party: the GCP project the organization is bound to.

            - `type: optional "gcp"`

              default: gcp

            - `project_number: string`

          - `Oidc object`

            Asserting party: a customer-registered OIDC federation issuer.

            - `type: optional "oidc"`

              default: oidc

            - `issuer: optional string or null`

              The federation issuer's URL. Null when the presented credential failed verification.

        - `ip_address: optional string or null`

        - `subject: optional string or null`

          The provider's verified identifier for the caller; its form depends on the provider.

        - `user_agent: optional string or null`

      - `AttestedDeviceActor object`

        An attested mobile device authenticated via Apple App Attest.

        - `type: optional "attested_device_actor"`

          default: attested_device_actor

        - `external_client_id: string`

        - `kid_hash: string`

        - `ip_address: optional string or null`

        - `user_agent: optional string or null`

    - `user_id: string`

    - `id: optional string`

      Unique identifier for the activity e.g. 'activity_abcd1234'

    - `created_at: optional string`

      When this activity occurred.

      format: date-time

    - `organization_id: optional string or null`

      Organization ID this activity is associated with

    - `organization_uuid: optional string or null`

      Organization UUID where the activity occurred. Null when the activity is not tied to an organization (for example, login and logout events or calls to the Compliance API).

  - `ScimUserDeleted object`

    A SCIM user was deleted.

    - `type: optional "scim_user_deleted"`

      default: scim_user_deleted

    - `actor: APIActor or UserActor or UnauthenticatedUserActor or 9 more`

      - `APIActor object`

        - `type: optional "api_actor"`

          default: api_actor

        - `api_key_id: string`

        - `ip_address: string`

        - `user_agent: string`

      - `UserActor object`

        - `type: optional "user_actor"`

          default: user_actor

        - `email_address: string`

          format: email

        - `ip_address: string`

        - `user_agent: string`

        - `user_id: string`

      - `UnauthenticatedUserActor object`

        - `type: optional "unauthenticated_user_actor"`

          default: unauthenticated_user_actor

        - `ip_address: string`

        - `user_agent: string`

        - `unauthenticated_email_address: optional string or null`

          format: email

      - `AnthropicActor object`

        - `type: optional "anthropic_actor"`

          default: anthropic_actor

        - `email_address: optional string or null`

          format: email

      - `SystemActor object`

        Automated background processing performed by Anthropic systems, acting
        without a user or customer credential.

        - `type: optional "system_actor"`

          default: system_actor

        - `service: optional string or null`

          Name of the automated process that performed the action, when known.

      - `AgentActor object`

        An agent acting under its own identity rather than a user's.

        - `type: optional "agent_actor"`

          default: agent_actor

        - `agent_id: string`

          The agent's ID, such as "cagt_01HX...".

      - `AdminAPIKeyActor object`

        - `type: optional "admin_api_key_actor"`

          default: admin_api_key_actor

        - `admin_api_key_id: string`

        - `ip_address: string`

        - `user_agent: string`

      - `ServiceAccountActor object`

        - `type: optional "service_account_actor"`

          default: service_account_actor

        - `ip_address: string`

        - `service_account_id: string`

        - `user_agent: string`

      - `ScimDirectorySyncActor object`

        - `type: optional "scim_directory_sync_actor"`

          default: scim_directory_sync_actor

        - `directory_id: string`

        - `workos_event_id: string`

        - `idp_connection_type: optional string or null`

      - `FederatedIdentityActor object`

        A federated external workload authenticated via a verified OIDC token.

        Carries the verified issuer, subject, and audience claims from the
        presented JWT.

        - `type: optional "federated_identity_actor"`

          default: federated_identity_actor

        - `issuer: string`

        - `subject: string`

        - `audience: optional array of string`

        - `ip_address: optional string or null`

        - `user_agent: optional string or null`

      - `FederatedActor object`

        An external identity asserted by a trusted provider — a cloud-provider
        gateway or a customer-registered federation issuer — acting without an
        Anthropic-provisioned account or service account.

        - `type: optional "federated_actor"`

          default: federated_actor

        - `provider: Aws or Azure or Gcp or Oidc`

          - `Aws object`

            Asserting party: the AWS account the organization is bound to.

            - `type: optional "aws"`

              default: aws

            - `account_id: string`

            - `signed_principal: string`

              The AWS-signed ARN of the IAM principal that requested the token.

          - `Azure object`

            Asserting party: the Azure subscription the organization is bound to.

            - `type: optional "azure"`

              default: azure

            - `subscription_id: string`

          - `Gcp object`

            Asserting party: the GCP project the organization is bound to.

            - `type: optional "gcp"`

              default: gcp

            - `project_number: string`

          - `Oidc object`

            Asserting party: a customer-registered OIDC federation issuer.

            - `type: optional "oidc"`

              default: oidc

            - `issuer: optional string or null`

              The federation issuer's URL. Null when the presented credential failed verification.

        - `ip_address: optional string or null`

        - `subject: optional string or null`

          The provider's verified identifier for the caller; its form depends on the provider.

        - `user_agent: optional string or null`

      - `AttestedDeviceActor object`

        An attested mobile device authenticated via Apple App Attest.

        - `type: optional "attested_device_actor"`

          default: attested_device_actor

        - `external_client_id: string`

        - `kid_hash: string`

        - `ip_address: optional string or null`

        - `user_agent: optional string or null`

    - `user_id: string`

    - `id: optional string`

      Unique identifier for the activity e.g. 'activity_abcd1234'

    - `created_at: optional string`

      When this activity occurred.

      format: date-time

    - `organization_id: optional string or null`

      Organization ID this activity is associated with

    - `organization_uuid: optional string or null`

      Organization UUID where the activity occurred. Null when the activity is not tied to an organization (for example, login and logout events or calls to the Compliance API).

    - `retained_by_another_directory: optional boolean or null`

      `true` if this deletion did not remove any of the user's organization memberships because another SCIM directory still lists the user. `null` or absent if it removed a membership, the user did not have any to remove, or this was not determined.

    - `retained_by_idp_connection_ids: optional array of string`

      The identity provider connections (e.g. "idpc_01Ab...") whose SCIM directories still list the user. Empty or absent unless `retained_by_another_directory` is `true`.

  - `ScimUserUpdated object`

    A SCIM user was updated.

    - `type: optional "scim_user_updated"`

      default: scim_user_updated

    - `actor: APIActor or UserActor or UnauthenticatedUserActor or 9 more`

      - `APIActor object`

        - `type: optional "api_actor"`

          default: api_actor

        - `api_key_id: string`

        - `ip_address: string`

        - `user_agent: string`

      - `UserActor object`

        - `type: optional "user_actor"`

          default: user_actor

        - `email_address: string`

          format: email

        - `ip_address: string`

        - `user_agent: string`

        - `user_id: string`

      - `UnauthenticatedUserActor object`

        - `type: optional "unauthenticated_user_actor"`

          default: unauthenticated_user_actor

        - `ip_address: string`

        - `user_agent: string`

        - `unauthenticated_email_address: optional string or null`

          format: email

      - `AnthropicActor object`

        - `type: optional "anthropic_actor"`

          default: anthropic_actor

        - `email_address: optional string or null`

          format: email

      - `SystemActor object`

        Automated background processing performed by Anthropic systems, acting
        without a user or customer credential.

        - `type: optional "system_actor"`

          default: system_actor

        - `service: optional string or null`

          Name of the automated process that performed the action, when known.

      - `AgentActor object`

        An agent acting under its own identity rather than a user's.

        - `type: optional "agent_actor"`

          default: agent_actor

        - `agent_id: string`

          The agent's ID, such as "cagt_01HX...".

      - `AdminAPIKeyActor object`

        - `type: optional "admin_api_key_actor"`

          default: admin_api_key_actor

        - `admin_api_key_id: string`

        - `ip_address: string`

        - `user_agent: string`

      - `ServiceAccountActor object`

        - `type: optional "service_account_actor"`

          default: service_account_actor

        - `ip_address: string`

        - `service_account_id: string`

        - `user_agent: string`

      - `ScimDirectorySyncActor object`

        - `type: optional "scim_directory_sync_actor"`

          default: scim_directory_sync_actor

        - `directory_id: string`

        - `workos_event_id: string`

        - `idp_connection_type: optional string or null`

      - `FederatedIdentityActor object`

        A federated external workload authenticated via a verified OIDC token.

        Carries the verified issuer, subject, and audience claims from the
        presented JWT.

        - `type: optional "federated_identity_actor"`

          default: federated_identity_actor

        - `issuer: string`

        - `subject: string`

        - `audience: optional array of string`

        - `ip_address: optional string or null`

        - `user_agent: optional string or null`

      - `FederatedActor object`

        An external identity asserted by a trusted provider — a cloud-provider
        gateway or a customer-registered federation issuer — acting without an
        Anthropic-provisioned account or service account.

        - `type: optional "federated_actor"`

          default: federated_actor

        - `provider: Aws or Azure or Gcp or Oidc`

          - `Aws object`

            Asserting party: the AWS account the organization is bound to.

            - `type: optional "aws"`

              default: aws

            - `account_id: string`

            - `signed_principal: string`

              The AWS-signed ARN of the IAM principal that requested the token.

          - `Azure object`

            Asserting party: the Azure subscription the organization is bound to.

            - `type: optional "azure"`

              default: azure

            - `subscription_id: string`

          - `Gcp object`

            Asserting party: the GCP project the organization is bound to.

            - `type: optional "gcp"`

              default: gcp

            - `project_number: string`

          - `Oidc object`

            Asserting party: a customer-registered OIDC federation issuer.

            - `type: optional "oidc"`

              default: oidc

            - `issuer: optional string or null`

              The federation issuer's URL. Null when the presented credential failed verification.

        - `ip_address: optional string or null`

        - `subject: optional string or null`

          The provider's verified identifier for the caller; its form depends on the provider.

        - `user_agent: optional string or null`

      - `AttestedDeviceActor object`

        An attested mobile device authenticated via Apple App Attest.

        - `type: optional "attested_device_actor"`

          default: attested_device_actor

        - `external_client_id: string`

        - `kid_hash: string`

        - `ip_address: optional string or null`

        - `user_agent: optional string or null`

    - `user_id: string`

    - `id: optional string`

      Unique identifier for the activity e.g. 'activity_abcd1234'

    - `created_at: optional string`

      When this activity occurred.

      format: date-time

    - `organization_id: optional string or null`

      Organization ID this activity is associated with

    - `organization_uuid: optional string or null`

      Organization UUID where the activity occurred. Null when the activity is not tied to an organization (for example, login and logout events or calls to the Compliance API).

  - `ScopedAPIKeyDeleted object`

    A scoped API key was deleted.

    - `type: optional "scoped_api_key_deleted"`

      default: scoped_api_key_deleted

    - `actor: APIActor or UserActor or UnauthenticatedUserActor or 9 more`

      - `APIActor object`

        - `type: optional "api_actor"`

          default: api_actor

        - `api_key_id: string`

        - `ip_address: string`

        - `user_agent: string`

      - `UserActor object`

        - `type: optional "user_actor"`

          default: user_actor

        - `email_address: string`

          format: email

        - `ip_address: string`

        - `user_agent: string`

        - `user_id: string`

      - `UnauthenticatedUserActor object`

        - `type: optional "unauthenticated_user_actor"`

          default: unauthenticated_user_actor

        - `ip_address: string`

        - `user_agent: string`

        - `unauthenticated_email_address: optional string or null`

          format: email

      - `AnthropicActor object`

        - `type: optional "anthropic_actor"`

          default: anthropic_actor

        - `email_address: optional string or null`

          format: email

      - `SystemActor object`

        Automated background processing performed by Anthropic systems, acting
        without a user or customer credential.

        - `type: optional "system_actor"`

          default: system_actor

        - `service: optional string or null`

          Name of the automated process that performed the action, when known.

      - `AgentActor object`

        An agent acting under its own identity rather than a user's.

        - `type: optional "agent_actor"`

          default: agent_actor

        - `agent_id: string`

          The agent's ID, such as "cagt_01HX...".

      - `AdminAPIKeyActor object`

        - `type: optional "admin_api_key_actor"`

          default: admin_api_key_actor

        - `admin_api_key_id: string`

        - `ip_address: string`

        - `user_agent: string`

      - `ServiceAccountActor object`

        - `type: optional "service_account_actor"`

          default: service_account_actor

        - `ip_address: string`

        - `service_account_id: string`

        - `user_agent: string`

      - `ScimDirectorySyncActor object`

        - `type: optional "scim_directory_sync_actor"`

          default: scim_directory_sync_actor

        - `directory_id: string`

        - `workos_event_id: string`

        - `idp_connection_type: optional string or null`

      - `FederatedIdentityActor object`

        A federated external workload authenticated via a verified OIDC token.

        Carries the verified issuer, subject, and audience claims from the
        presented JWT.

        - `type: optional "federated_identity_actor"`

          default: federated_identity_actor

        - `issuer: string`

        - `subject: string`

        - `audience: optional array of string`

        - `ip_address: optional string or null`

        - `user_agent: optional string or null`

      - `FederatedActor object`

        An external identity asserted by a trusted provider — a cloud-provider
        gateway or a customer-registered federation issuer — acting without an
        Anthropic-provisioned account or service account.

        - `type: optional "federated_actor"`

          default: federated_actor

        - `provider: Aws or Azure or Gcp or Oidc`

          - `Aws object`

            Asserting party: the AWS account the organization is bound to.

            - `type: optional "aws"`

              default: aws

            - `account_id: string`

            - `signed_principal: string`

              The AWS-signed ARN of the IAM principal that requested the token.

          - `Azure object`

            Asserting party: the Azure subscription the organization is bound to.

            - `type: optional "azure"`

              default: azure

            - `subscription_id: string`

          - `Gcp object`

            Asserting party: the GCP project the organization is bound to.

            - `type: optional "gcp"`

              default: gcp

            - `project_number: string`

          - `Oidc object`

            Asserting party: a customer-registered OIDC federation issuer.

            - `type: optional "oidc"`

              default: oidc

            - `issuer: optional string or null`

              The federation issuer's URL. Null when the presented credential failed verification.

        - `ip_address: optional string or null`

        - `subject: optional string or null`

          The provider's verified identifier for the caller; its form depends on the provider.

        - `user_agent: optional string or null`

      - `AttestedDeviceActor object`

        An attested mobile device authenticated via Apple App Attest.

        - `type: optional "attested_device_actor"`

          default: attested_device_actor

        - `external_client_id: string`

        - `kid_hash: string`

        - `ip_address: optional string or null`

        - `user_agent: optional string or null`

    - `api_key_id: string`

      Tagged ID of the deleted scoped API key

    - `api_key_name: string`

      Name of the deleted scoped API key

    - `id: optional string`

      Unique identifier for the activity e.g. 'activity_abcd1234'

    - `created_at: optional string`

      When this activity occurred.

      format: date-time

    - `organization_id: optional string or null`

      Organization ID this activity is associated with

    - `organization_uuid: optional string or null`

      Organization UUID where the activity occurred. Null when the activity is not tied to an organization (for example, login and logout events or calls to the Compliance API).

    - `scopes: optional array of string`

      Scopes the deleted key had

  - `ScopedAPIKeyUpdated object`

    A scoped API key was renamed or its activation state changed.

    - `type: optional "scoped_api_key_updated"`

      default: scoped_api_key_updated

    - `actor: APIActor or UserActor or UnauthenticatedUserActor or 9 more`

      - `APIActor object`

        - `type: optional "api_actor"`

          default: api_actor

        - `api_key_id: string`

        - `ip_address: string`

        - `user_agent: string`

      - `UserActor object`

        - `type: optional "user_actor"`

          default: user_actor

        - `email_address: string`

          format: email

        - `ip_address: string`

        - `user_agent: string`

        - `user_id: string`

      - `UnauthenticatedUserActor object`

        - `type: optional "unauthenticated_user_actor"`

          default: unauthenticated_user_actor

        - `ip_address: string`

        - `user_agent: string`

        - `unauthenticated_email_address: optional string or null`

          format: email

      - `AnthropicActor object`

        - `type: optional "anthropic_actor"`

          default: anthropic_actor

        - `email_address: optional string or null`

          format: email

      - `SystemActor object`

        Automated background processing performed by Anthropic systems, acting
        without a user or customer credential.

        - `type: optional "system_actor"`

          default: system_actor

        - `service: optional string or null`

          Name of the automated process that performed the action, when known.

      - `AgentActor object`

        An agent acting under its own identity rather than a user's.

        - `type: optional "agent_actor"`

          default: agent_actor

        - `agent_id: string`

          The agent's ID, such as "cagt_01HX...".

      - `AdminAPIKeyActor object`

        - `type: optional "admin_api_key_actor"`

          default: admin_api_key_actor

        - `admin_api_key_id: string`

        - `ip_address: string`

        - `user_agent: string`

      - `ServiceAccountActor object`

        - `type: optional "service_account_actor"`

          default: service_account_actor

        - `ip_address: string`

        - `service_account_id: string`

        - `user_agent: string`

      - `ScimDirectorySyncActor object`

        - `type: optional "scim_directory_sync_actor"`

          default: scim_directory_sync_actor

        - `directory_id: string`

        - `workos_event_id: string`

        - `idp_connection_type: optional string or null`

      - `FederatedIdentityActor object`

        A federated external workload authenticated via a verified OIDC token.

        Carries the verified issuer, subject, and audience claims from the
        presented JWT.

        - `type: optional "federated_identity_actor"`

          default: federated_identity_actor

        - `issuer: string`

        - `subject: string`

        - `audience: optional array of string`

        - `ip_address: optional string or null`

        - `user_agent: optional string or null`

      - `FederatedActor object`

        An external identity asserted by a trusted provider — a cloud-provider
        gateway or a customer-registered federation issuer — acting without an
        Anthropic-provisioned account or service account.

        - `type: optional "federated_actor"`

          default: federated_actor

        - `provider: Aws or Azure or Gcp or Oidc`

          - `Aws object`

            Asserting party: the AWS account the organization is bound to.

            - `type: optional "aws"`

              default: aws

            - `account_id: string`

            - `signed_principal: string`

              The AWS-signed ARN of the IAM principal that requested the token.

          - `Azure object`

            Asserting party: the Azure subscription the organization is bound to.

            - `type: optional "azure"`

              default: azure

            - `subscription_id: string`

          - `Gcp object`

            Asserting party: the GCP project the organization is bound to.

            - `type: optional "gcp"`

              default: gcp

            - `project_number: string`

          - `Oidc object`

            Asserting party: a customer-registered OIDC federation issuer.

            - `type: optional "oidc"`

              default: oidc

            - `issuer: optional string or null`

              The federation issuer's URL. Null when the presented credential failed verification.

        - `ip_address: optional string or null`

        - `subject: optional string or null`

          The provider's verified identifier for the caller; its form depends on the provider.

        - `user_agent: optional string or null`

      - `AttestedDeviceActor object`

        An attested mobile device authenticated via Apple App Attest.

        - `type: optional "attested_device_actor"`

          default: attested_device_actor

        - `external_client_id: string`

        - `kid_hash: string`

        - `ip_address: optional string or null`

        - `user_agent: optional string or null`

    - `api_key_id: string`

      Tagged ID of the updated scoped API key

    - `id: optional string`

      Unique identifier for the activity e.g. 'activity_abcd1234'

    - `created_at: optional string`

      When this activity occurred.

      format: date-time

    - `organization_id: optional string or null`

      Organization ID this activity is associated with

    - `organization_uuid: optional string or null`

      Organization UUID where the activity occurred. Null when the activity is not tied to an organization (for example, login and logout events or calls to the Compliance API).

    - `updates: optional array of object`

      The field-level changes applied in this update

      - `type: "activation_state" or "name" or "unspecified"`

        The scoped API key field that changed

        - `"activation_state"`

        - `"name"`

        - `"unspecified"`

      - `current_value: string`

        Field value immediately after this change

      - `previous_value: string`

        Field value immediately before this change

  - `SeatTierChangesCancelled object`

    Scheduled seat tier downgrades were cancelled.

    - `type: optional "seat_tier_changes_cancelled"`

      default: seat_tier_changes_cancelled

    - `actor: APIActor or UserActor or UnauthenticatedUserActor or 9 more`

      - `APIActor object`

        - `type: optional "api_actor"`

          default: api_actor

        - `api_key_id: string`

        - `ip_address: string`

        - `user_agent: string`

      - `UserActor object`

        - `type: optional "user_actor"`

          default: user_actor

        - `email_address: string`

          format: email

        - `ip_address: string`

        - `user_agent: string`

        - `user_id: string`

      - `UnauthenticatedUserActor object`

        - `type: optional "unauthenticated_user_actor"`

          default: unauthenticated_user_actor

        - `ip_address: string`

        - `user_agent: string`

        - `unauthenticated_email_address: optional string or null`

          format: email

      - `AnthropicActor object`

        - `type: optional "anthropic_actor"`

          default: anthropic_actor

        - `email_address: optional string or null`

          format: email

      - `SystemActor object`

        Automated background processing performed by Anthropic systems, acting
        without a user or customer credential.

        - `type: optional "system_actor"`

          default: system_actor

        - `service: optional string or null`

          Name of the automated process that performed the action, when known.

      - `AgentActor object`

        An agent acting under its own identity rather than a user's.

        - `type: optional "agent_actor"`

          default: agent_actor

        - `agent_id: string`

          The agent's ID, such as "cagt_01HX...".

      - `AdminAPIKeyActor object`

        - `type: optional "admin_api_key_actor"`

          default: admin_api_key_actor

        - `admin_api_key_id: string`

        - `ip_address: string`

        - `user_agent: string`

      - `ServiceAccountActor object`

        - `type: optional "service_account_actor"`

          default: service_account_actor

        - `ip_address: string`

        - `service_account_id: string`

        - `user_agent: string`

      - `ScimDirectorySyncActor object`

        - `type: optional "scim_directory_sync_actor"`

          default: scim_directory_sync_actor

        - `directory_id: string`

        - `workos_event_id: string`

        - `idp_connection_type: optional string or null`

      - `FederatedIdentityActor object`

        A federated external workload authenticated via a verified OIDC token.

        Carries the verified issuer, subject, and audience claims from the
        presented JWT.

        - `type: optional "federated_identity_actor"`

          default: federated_identity_actor

        - `issuer: string`

        - `subject: string`

        - `audience: optional array of string`

        - `ip_address: optional string or null`

        - `user_agent: optional string or null`

      - `FederatedActor object`

        An external identity asserted by a trusted provider — a cloud-provider
        gateway or a customer-registered federation issuer — acting without an
        Anthropic-provisioned account or service account.

        - `type: optional "federated_actor"`

          default: federated_actor

        - `provider: Aws or Azure or Gcp or Oidc`

          - `Aws object`

            Asserting party: the AWS account the organization is bound to.

            - `type: optional "aws"`

              default: aws

            - `account_id: string`

            - `signed_principal: string`

              The AWS-signed ARN of the IAM principal that requested the token.

          - `Azure object`

            Asserting party: the Azure subscription the organization is bound to.

            - `type: optional "azure"`

              default: azure

            - `subscription_id: string`

          - `Gcp object`

            Asserting party: the GCP project the organization is bound to.

            - `type: optional "gcp"`

              default: gcp

            - `project_number: string`

          - `Oidc object`

            Asserting party: a customer-registered OIDC federation issuer.

            - `type: optional "oidc"`

              default: oidc

            - `issuer: optional string or null`

              The federation issuer's URL. Null when the presented credential failed verification.

        - `ip_address: optional string or null`

        - `subject: optional string or null`

          The provider's verified identifier for the caller; its form depends on the provider.

        - `user_agent: optional string or null`

      - `AttestedDeviceActor object`

        An attested mobile device authenticated via Apple App Attest.

        - `type: optional "attested_device_actor"`

          default: attested_device_actor

        - `external_client_id: string`

        - `kid_hash: string`

        - `ip_address: optional string or null`

        - `user_agent: optional string or null`

    - `id: optional string`

      Unique identifier for the activity e.g. 'activity_abcd1234'

    - `created_at: optional string`

      When this activity occurred.

      format: date-time

    - `organization_id: optional string or null`

      Organization ID this activity is associated with

    - `organization_uuid: optional string or null`

      Organization UUID where the activity occurred. Null when the activity is not tied to an organization (for example, login and logout events or calls to the Compliance API).

  - `SeatTiersPurchased object`

    Seat tiers were purchased or upgraded on a subscription.

    - `type: optional "seat_tiers_purchased"`

      default: seat_tiers_purchased

    - `actor: APIActor or UserActor or UnauthenticatedUserActor or 9 more`

      - `APIActor object`

        - `type: optional "api_actor"`

          default: api_actor

        - `api_key_id: string`

        - `ip_address: string`

        - `user_agent: string`

      - `UserActor object`

        - `type: optional "user_actor"`

          default: user_actor

        - `email_address: string`

          format: email

        - `ip_address: string`

        - `user_agent: string`

        - `user_id: string`

      - `UnauthenticatedUserActor object`

        - `type: optional "unauthenticated_user_actor"`

          default: unauthenticated_user_actor

        - `ip_address: string`

        - `user_agent: string`

        - `unauthenticated_email_address: optional string or null`

          format: email

      - `AnthropicActor object`

        - `type: optional "anthropic_actor"`

          default: anthropic_actor

        - `email_address: optional string or null`

          format: email

      - `SystemActor object`

        Automated background processing performed by Anthropic systems, acting
        without a user or customer credential.

        - `type: optional "system_actor"`

          default: system_actor

        - `service: optional string or null`

          Name of the automated process that performed the action, when known.

      - `AgentActor object`

        An agent acting under its own identity rather than a user's.

        - `type: optional "agent_actor"`

          default: agent_actor

        - `agent_id: string`

          The agent's ID, such as "cagt_01HX...".

      - `AdminAPIKeyActor object`

        - `type: optional "admin_api_key_actor"`

          default: admin_api_key_actor

        - `admin_api_key_id: string`

        - `ip_address: string`

        - `user_agent: string`

      - `ServiceAccountActor object`

        - `type: optional "service_account_actor"`

          default: service_account_actor

        - `ip_address: string`

        - `service_account_id: string`

        - `user_agent: string`

      - `ScimDirectorySyncActor object`

        - `type: optional "scim_directory_sync_actor"`

          default: scim_directory_sync_actor

        - `directory_id: string`

        - `workos_event_id: string`

        - `idp_connection_type: optional string or null`

      - `FederatedIdentityActor object`

        A federated external workload authenticated via a verified OIDC token.

        Carries the verified issuer, subject, and audience claims from the
        presented JWT.

        - `type: optional "federated_identity_actor"`

          default: federated_identity_actor

        - `issuer: string`

        - `subject: string`

        - `audience: optional array of string`

        - `ip_address: optional string or null`

        - `user_agent: optional string or null`

      - `FederatedActor object`

        An external identity asserted by a trusted provider — a cloud-provider
        gateway or a customer-registered federation issuer — acting without an
        Anthropic-provisioned account or service account.

        - `type: optional "federated_actor"`

          default: federated_actor

        - `provider: Aws or Azure or Gcp or Oidc`

          - `Aws object`

            Asserting party: the AWS account the organization is bound to.

            - `type: optional "aws"`

              default: aws

            - `account_id: string`

            - `signed_principal: string`

              The AWS-signed ARN of the IAM principal that requested the token.

          - `Azure object`

            Asserting party: the Azure subscription the organization is bound to.

            - `type: optional "azure"`

              default: azure

            - `subscription_id: string`

          - `Gcp object`

            Asserting party: the GCP project the organization is bound to.

            - `type: optional "gcp"`

              default: gcp

            - `project_number: string`

          - `Oidc object`

            Asserting party: a customer-registered OIDC federation issuer.

            - `type: optional "oidc"`

              default: oidc

            - `issuer: optional string or null`

              The federation issuer's URL. Null when the presented credential failed verification.

        - `ip_address: optional string or null`

        - `subject: optional string or null`

          The provider's verified identifier for the caller; its form depends on the provider.

        - `user_agent: optional string or null`

      - `AttestedDeviceActor object`

        An attested mobile device authenticated via Apple App Attest.

        - `type: optional "attested_device_actor"`

          default: attested_device_actor

        - `external_client_id: string`

        - `kid_hash: string`

        - `ip_address: optional string or null`

        - `user_agent: optional string or null`

    - `id: optional string`

      Unique identifier for the activity e.g. 'activity_abcd1234'

    - `created_at: optional string`

      When this activity occurred.

      format: date-time

    - `item_allocations: optional map[number] or null`

      Desired seat tier allocations (item type to quantity).

    - `organization_id: optional string or null`

      Organization ID this activity is associated with

    - `organization_uuid: optional string or null`

      Organization UUID where the activity occurred. Null when the activity is not tied to an organization (for example, login and logout events or calls to the Compliance API).

  - `ServiceCreated object`

    Activity logged when an org service is explicitly created.

    - `type: optional "service_created"`

      default: service_created

    - `actor: APIActor or UserActor or UnauthenticatedUserActor or 9 more`

      - `APIActor object`

        - `type: optional "api_actor"`

          default: api_actor

        - `api_key_id: string`

        - `ip_address: string`

        - `user_agent: string`

      - `UserActor object`

        - `type: optional "user_actor"`

          default: user_actor

        - `email_address: string`

          format: email

        - `ip_address: string`

        - `user_agent: string`

        - `user_id: string`

      - `UnauthenticatedUserActor object`

        - `type: optional "unauthenticated_user_actor"`

          default: unauthenticated_user_actor

        - `ip_address: string`

        - `user_agent: string`

        - `unauthenticated_email_address: optional string or null`

          format: email

      - `AnthropicActor object`

        - `type: optional "anthropic_actor"`

          default: anthropic_actor

        - `email_address: optional string or null`

          format: email

      - `SystemActor object`

        Automated background processing performed by Anthropic systems, acting
        without a user or customer credential.

        - `type: optional "system_actor"`

          default: system_actor

        - `service: optional string or null`

          Name of the automated process that performed the action, when known.

      - `AgentActor object`

        An agent acting under its own identity rather than a user's.

        - `type: optional "agent_actor"`

          default: agent_actor

        - `agent_id: string`

          The agent's ID, such as "cagt_01HX...".

      - `AdminAPIKeyActor object`

        - `type: optional "admin_api_key_actor"`

          default: admin_api_key_actor

        - `admin_api_key_id: string`

        - `ip_address: string`

        - `user_agent: string`

      - `ServiceAccountActor object`

        - `type: optional "service_account_actor"`

          default: service_account_actor

        - `ip_address: string`

        - `service_account_id: string`

        - `user_agent: string`

      - `ScimDirectorySyncActor object`

        - `type: optional "scim_directory_sync_actor"`

          default: scim_directory_sync_actor

        - `directory_id: string`

        - `workos_event_id: string`

        - `idp_connection_type: optional string or null`

      - `FederatedIdentityActor object`

        A federated external workload authenticated via a verified OIDC token.

        Carries the verified issuer, subject, and audience claims from the
        presented JWT.

        - `type: optional "federated_identity_actor"`

          default: federated_identity_actor

        - `issuer: string`

        - `subject: string`

        - `audience: optional array of string`

        - `ip_address: optional string or null`

        - `user_agent: optional string or null`

      - `FederatedActor object`

        An external identity asserted by a trusted provider — a cloud-provider
        gateway or a customer-registered federation issuer — acting without an
        Anthropic-provisioned account or service account.

        - `type: optional "federated_actor"`

          default: federated_actor

        - `provider: Aws or Azure or Gcp or Oidc`

          - `Aws object`

            Asserting party: the AWS account the organization is bound to.

            - `type: optional "aws"`

              default: aws

            - `account_id: string`

            - `signed_principal: string`

              The AWS-signed ARN of the IAM principal that requested the token.

          - `Azure object`

            Asserting party: the Azure subscription the organization is bound to.

            - `type: optional "azure"`

              default: azure

            - `subscription_id: string`

          - `Gcp object`

            Asserting party: the GCP project the organization is bound to.

            - `type: optional "gcp"`

              default: gcp

            - `project_number: string`

          - `Oidc object`

            Asserting party: a customer-registered OIDC federation issuer.

            - `type: optional "oidc"`

              default: oidc

            - `issuer: optional string or null`

              The federation issuer's URL. Null when the presented credential failed verification.

        - `ip_address: optional string or null`

        - `subject: optional string or null`

          The provider's verified identifier for the caller; its form depends on the provider.

        - `user_agent: optional string or null`

      - `AttestedDeviceActor object`

        An attested mobile device authenticated via Apple App Attest.

        - `type: optional "attested_device_actor"`

          default: attested_device_actor

        - `external_client_id: string`

        - `kid_hash: string`

        - `ip_address: optional string or null`

        - `user_agent: optional string or null`

    - `service_name: string`

      The org service name (e.g., 'external:my-service')

    - `id: optional string`

      Unique identifier for the activity e.g. 'activity_abcd1234'

    - `created_at: optional string`

      When this activity occurred.

      format: date-time

    - `organization_id: optional string or null`

      Organization ID this activity is associated with

    - `organization_uuid: optional string or null`

      Organization UUID where the activity occurred. Null when the activity is not tied to an organization (for example, login and logout events or calls to the Compliance API).

  - `ServiceDeleted object`

    Activity logged when an org service is deleted.

    - `type: optional "service_deleted"`

      default: service_deleted

    - `actor: APIActor or UserActor or UnauthenticatedUserActor or 9 more`

      - `APIActor object`

        - `type: optional "api_actor"`

          default: api_actor

        - `api_key_id: string`

        - `ip_address: string`

        - `user_agent: string`

      - `UserActor object`

        - `type: optional "user_actor"`

          default: user_actor

        - `email_address: string`

          format: email

        - `ip_address: string`

        - `user_agent: string`

        - `user_id: string`

      - `UnauthenticatedUserActor object`

        - `type: optional "unauthenticated_user_actor"`

          default: unauthenticated_user_actor

        - `ip_address: string`

        - `user_agent: string`

        - `unauthenticated_email_address: optional string or null`

          format: email

      - `AnthropicActor object`

        - `type: optional "anthropic_actor"`

          default: anthropic_actor

        - `email_address: optional string or null`

          format: email

      - `SystemActor object`

        Automated background processing performed by Anthropic systems, acting
        without a user or customer credential.

        - `type: optional "system_actor"`

          default: system_actor

        - `service: optional string or null`

          Name of the automated process that performed the action, when known.

      - `AgentActor object`

        An agent acting under its own identity rather than a user's.

        - `type: optional "agent_actor"`

          default: agent_actor

        - `agent_id: string`

          The agent's ID, such as "cagt_01HX...".

      - `AdminAPIKeyActor object`

        - `type: optional "admin_api_key_actor"`

          default: admin_api_key_actor

        - `admin_api_key_id: string`

        - `ip_address: string`

        - `user_agent: string`

      - `ServiceAccountActor object`

        - `type: optional "service_account_actor"`

          default: service_account_actor

        - `ip_address: string`

        - `service_account_id: string`

        - `user_agent: string`

      - `ScimDirectorySyncActor object`

        - `type: optional "scim_directory_sync_actor"`

          default: scim_directory_sync_actor

        - `directory_id: string`

        - `workos_event_id: string`

        - `idp_connection_type: optional string or null`

      - `FederatedIdentityActor object`

        A federated external workload authenticated via a verified OIDC token.

        Carries the verified issuer, subject, and audience claims from the
        presented JWT.

        - `type: optional "federated_identity_actor"`

          default: federated_identity_actor

        - `issuer: string`

        - `subject: string`

        - `audience: optional array of string`

        - `ip_address: optional string or null`

        - `user_agent: optional string or null`

      - `FederatedActor object`

        An external identity asserted by a trusted provider — a cloud-provider
        gateway or a customer-registered federation issuer — acting without an
        Anthropic-provisioned account or service account.

        - `type: optional "federated_actor"`

          default: federated_actor

        - `provider: Aws or Azure or Gcp or Oidc`

          - `Aws object`

            Asserting party: the AWS account the organization is bound to.

            - `type: optional "aws"`

              default: aws

            - `account_id: string`

            - `signed_principal: string`

              The AWS-signed ARN of the IAM principal that requested the token.

          - `Azure object`

            Asserting party: the Azure subscription the organization is bound to.

            - `type: optional "azure"`

              default: azure

            - `subscription_id: string`

          - `Gcp object`

            Asserting party: the GCP project the organization is bound to.

            - `type: optional "gcp"`

              default: gcp

            - `project_number: string`

          - `Oidc object`

            Asserting party: a customer-registered OIDC federation issuer.

            - `type: optional "oidc"`

              default: oidc

            - `issuer: optional string or null`

              The federation issuer's URL. Null when the presented credential failed verification.

        - `ip_address: optional string or null`

        - `subject: optional string or null`

          The provider's verified identifier for the caller; its form depends on the provider.

        - `user_agent: optional string or null`

      - `AttestedDeviceActor object`

        An attested mobile device authenticated via Apple App Attest.

        - `type: optional "attested_device_actor"`

          default: attested_device_actor

        - `external_client_id: string`

        - `kid_hash: string`

        - `ip_address: optional string or null`

        - `user_agent: optional string or null`

    - `service_name: string`

      The org service name (e.g., 'external:my-service')

    - `id: optional string`

      Unique identifier for the activity e.g. 'activity_abcd1234'

    - `created_at: optional string`

      When this activity occurred.

      format: date-time

    - `organization_id: optional string or null`

      Organization ID this activity is associated with

    - `organization_uuid: optional string or null`

      Organization UUID where the activity occurred. Null when the activity is not tied to an organization (for example, login and logout events or calls to the Compliance API).

  - `ServiceKeyCreated object`

    Activity logged when a new org service key is created.

    - `type: optional "service_key_created"`

      default: service_key_created

    - `actor: APIActor or UserActor or UnauthenticatedUserActor or 9 more`

      - `APIActor object`

        - `type: optional "api_actor"`

          default: api_actor

        - `api_key_id: string`

        - `ip_address: string`

        - `user_agent: string`

      - `UserActor object`

        - `type: optional "user_actor"`

          default: user_actor

        - `email_address: string`

          format: email

        - `ip_address: string`

        - `user_agent: string`

        - `user_id: string`

      - `UnauthenticatedUserActor object`

        - `type: optional "unauthenticated_user_actor"`

          default: unauthenticated_user_actor

        - `ip_address: string`

        - `user_agent: string`

        - `unauthenticated_email_address: optional string or null`

          format: email

      - `AnthropicActor object`

        - `type: optional "anthropic_actor"`

          default: anthropic_actor

        - `email_address: optional string or null`

          format: email

      - `SystemActor object`

        Automated background processing performed by Anthropic systems, acting
        without a user or customer credential.

        - `type: optional "system_actor"`

          default: system_actor

        - `service: optional string or null`

          Name of the automated process that performed the action, when known.

      - `AgentActor object`

        An agent acting under its own identity rather than a user's.

        - `type: optional "agent_actor"`

          default: agent_actor

        - `agent_id: string`

          The agent's ID, such as "cagt_01HX...".

      - `AdminAPIKeyActor object`

        - `type: optional "admin_api_key_actor"`

          default: admin_api_key_actor

        - `admin_api_key_id: string`

        - `ip_address: string`

        - `user_agent: string`

      - `ServiceAccountActor object`

        - `type: optional "service_account_actor"`

          default: service_account_actor

        - `ip_address: string`

        - `service_account_id: string`

        - `user_agent: string`

      - `ScimDirectorySyncActor object`

        - `type: optional "scim_directory_sync_actor"`

          default: scim_directory_sync_actor

        - `directory_id: string`

        - `workos_event_id: string`

        - `idp_connection_type: optional string or null`

      - `FederatedIdentityActor object`

        A federated external workload authenticated via a verified OIDC token.

        Carries the verified issuer, subject, and audience claims from the
        presented JWT.

        - `type: optional "federated_identity_actor"`

          default: federated_identity_actor

        - `issuer: string`

        - `subject: string`

        - `audience: optional array of string`

        - `ip_address: optional string or null`

        - `user_agent: optional string or null`

      - `FederatedActor object`

        An external identity asserted by a trusted provider — a cloud-provider
        gateway or a customer-registered federation issuer — acting without an
        Anthropic-provisioned account or service account.

        - `type: optional "federated_actor"`

          default: federated_actor

        - `provider: Aws or Azure or Gcp or Oidc`

          - `Aws object`

            Asserting party: the AWS account the organization is bound to.

            - `type: optional "aws"`

              default: aws

            - `account_id: string`

            - `signed_principal: string`

              The AWS-signed ARN of the IAM principal that requested the token.

          - `Azure object`

            Asserting party: the Azure subscription the organization is bound to.

            - `type: optional "azure"`

              default: azure

            - `subscription_id: string`

          - `Gcp object`

            Asserting party: the GCP project the organization is bound to.

            - `type: optional "gcp"`

              default: gcp

            - `project_number: string`

          - `Oidc object`

            Asserting party: a customer-registered OIDC federation issuer.

            - `type: optional "oidc"`

              default: oidc

            - `issuer: optional string or null`

              The federation issuer's URL. Null when the presented credential failed verification.

        - `ip_address: optional string or null`

        - `subject: optional string or null`

          The provider's verified identifier for the caller; its form depends on the provider.

        - `user_agent: optional string or null`

      - `AttestedDeviceActor object`

        An attested mobile device authenticated via Apple App Attest.

        - `type: optional "attested_device_actor"`

          default: attested_device_actor

        - `external_client_id: string`

        - `kid_hash: string`

        - `ip_address: optional string or null`

        - `user_agent: optional string or null`

    - `is_service_created: boolean`

      Whether the org service was implicitly created in this request

    - `key_name: string`

      The human-readable name of the key

    - `service_name: string`

      The service name this key belongs to

    - `id: optional string`

      Unique identifier for the activity e.g. 'activity_abcd1234'

    - `created_at: optional string`

      When this activity occurred.

      format: date-time

    - `organization_id: optional string or null`

      Organization ID this activity is associated with

    - `organization_uuid: optional string or null`

      Organization UUID where the activity occurred. Null when the activity is not tied to an organization (for example, login and logout events or calls to the Compliance API).

    - `scopes: optional array of string`

      The scopes granted to this service key

    - `service_key_id: optional string or null`

      The ID of the created service key

  - `ServiceKeyRevoked object`

    Activity logged when an org service key is revoked.

    - `type: optional "service_key_revoked"`

      default: service_key_revoked

    - `actor: APIActor or UserActor or UnauthenticatedUserActor or 9 more`

      - `APIActor object`

        - `type: optional "api_actor"`

          default: api_actor

        - `api_key_id: string`

        - `ip_address: string`

        - `user_agent: string`

      - `UserActor object`

        - `type: optional "user_actor"`

          default: user_actor

        - `email_address: string`

          format: email

        - `ip_address: string`

        - `user_agent: string`

        - `user_id: string`

      - `UnauthenticatedUserActor object`

        - `type: optional "unauthenticated_user_actor"`

          default: unauthenticated_user_actor

        - `ip_address: string`

        - `user_agent: string`

        - `unauthenticated_email_address: optional string or null`

          format: email

      - `AnthropicActor object`

        - `type: optional "anthropic_actor"`

          default: anthropic_actor

        - `email_address: optional string or null`

          format: email

      - `SystemActor object`

        Automated background processing performed by Anthropic systems, acting
        without a user or customer credential.

        - `type: optional "system_actor"`

          default: system_actor

        - `service: optional string or null`

          Name of the automated process that performed the action, when known.

      - `AgentActor object`

        An agent acting under its own identity rather than a user's.

        - `type: optional "agent_actor"`

          default: agent_actor

        - `agent_id: string`

          The agent's ID, such as "cagt_01HX...".

      - `AdminAPIKeyActor object`

        - `type: optional "admin_api_key_actor"`

          default: admin_api_key_actor

        - `admin_api_key_id: string`

        - `ip_address: string`

        - `user_agent: string`

      - `ServiceAccountActor object`

        - `type: optional "service_account_actor"`

          default: service_account_actor

        - `ip_address: string`

        - `service_account_id: string`

        - `user_agent: string`

      - `ScimDirectorySyncActor object`

        - `type: optional "scim_directory_sync_actor"`

          default: scim_directory_sync_actor

        - `directory_id: string`

        - `workos_event_id: string`

        - `idp_connection_type: optional string or null`

      - `FederatedIdentityActor object`

        A federated external workload authenticated via a verified OIDC token.

        Carries the verified issuer, subject, and audience claims from the
        presented JWT.

        - `type: optional "federated_identity_actor"`

          default: federated_identity_actor

        - `issuer: string`

        - `subject: string`

        - `audience: optional array of string`

        - `ip_address: optional string or null`

        - `user_agent: optional string or null`

      - `FederatedActor object`

        An external identity asserted by a trusted provider — a cloud-provider
        gateway or a customer-registered federation issuer — acting without an
        Anthropic-provisioned account or service account.

        - `type: optional "federated_actor"`

          default: federated_actor

        - `provider: Aws or Azure or Gcp or Oidc`

          - `Aws object`

            Asserting party: the AWS account the organization is bound to.

            - `type: optional "aws"`

              default: aws

            - `account_id: string`

            - `signed_principal: string`

              The AWS-signed ARN of the IAM principal that requested the token.

          - `Azure object`

            Asserting party: the Azure subscription the organization is bound to.

            - `type: optional "azure"`

              default: azure

            - `subscription_id: string`

          - `Gcp object`

            Asserting party: the GCP project the organization is bound to.

            - `type: optional "gcp"`

              default: gcp

            - `project_number: string`

          - `Oidc object`

            Asserting party: a customer-registered OIDC federation issuer.

            - `type: optional "oidc"`

              default: oidc

            - `issuer: optional string or null`

              The federation issuer's URL. Null when the presented credential failed verification.

        - `ip_address: optional string or null`

        - `subject: optional string or null`

          The provider's verified identifier for the caller; its form depends on the provider.

        - `user_agent: optional string or null`

      - `AttestedDeviceActor object`

        An attested mobile device authenticated via Apple App Attest.

        - `type: optional "attested_device_actor"`

          default: attested_device_actor

        - `external_client_id: string`

        - `kid_hash: string`

        - `ip_address: optional string or null`

        - `user_agent: optional string or null`

    - `service_key_id: string`

      The tagged ID of the revoked service key

    - `service_name: string`

      The service name this key belongs to

    - `id: optional string`

      Unique identifier for the activity e.g. 'activity_abcd1234'

    - `created_at: optional string`

      When this activity occurred.

      format: date-time

    - `organization_id: optional string or null`

      Organization ID this activity is associated with

    - `organization_uuid: optional string or null`

      Organization UUID where the activity occurred. Null when the activity is not tied to an organization (for example, login and logout events or calls to the Compliance API).

  - `SessionRevoked object`

    User revoked a specific session.

    - `type: optional "session_revoked"`

      default: session_revoked

    - `actor: APIActor or UserActor or UnauthenticatedUserActor or 9 more`

      - `APIActor object`

        - `type: optional "api_actor"`

          default: api_actor

        - `api_key_id: string`

        - `ip_address: string`

        - `user_agent: string`

      - `UserActor object`

        - `type: optional "user_actor"`

          default: user_actor

        - `email_address: string`

          format: email

        - `ip_address: string`

        - `user_agent: string`

        - `user_id: string`

      - `UnauthenticatedUserActor object`

        - `type: optional "unauthenticated_user_actor"`

          default: unauthenticated_user_actor

        - `ip_address: string`

        - `user_agent: string`

        - `unauthenticated_email_address: optional string or null`

          format: email

      - `AnthropicActor object`

        - `type: optional "anthropic_actor"`

          default: anthropic_actor

        - `email_address: optional string or null`

          format: email

      - `SystemActor object`

        Automated background processing performed by Anthropic systems, acting
        without a user or customer credential.

        - `type: optional "system_actor"`

          default: system_actor

        - `service: optional string or null`

          Name of the automated process that performed the action, when known.

      - `AgentActor object`

        An agent acting under its own identity rather than a user's.

        - `type: optional "agent_actor"`

          default: agent_actor

        - `agent_id: string`

          The agent's ID, such as "cagt_01HX...".

      - `AdminAPIKeyActor object`

        - `type: optional "admin_api_key_actor"`

          default: admin_api_key_actor

        - `admin_api_key_id: string`

        - `ip_address: string`

        - `user_agent: string`

      - `ServiceAccountActor object`

        - `type: optional "service_account_actor"`

          default: service_account_actor

        - `ip_address: string`

        - `service_account_id: string`

        - `user_agent: string`

      - `ScimDirectorySyncActor object`

        - `type: optional "scim_directory_sync_actor"`

          default: scim_directory_sync_actor

        - `directory_id: string`

        - `workos_event_id: string`

        - `idp_connection_type: optional string or null`

      - `FederatedIdentityActor object`

        A federated external workload authenticated via a verified OIDC token.

        Carries the verified issuer, subject, and audience claims from the
        presented JWT.

        - `type: optional "federated_identity_actor"`

          default: federated_identity_actor

        - `issuer: string`

        - `subject: string`

        - `audience: optional array of string`

        - `ip_address: optional string or null`

        - `user_agent: optional string or null`

      - `FederatedActor object`

        An external identity asserted by a trusted provider — a cloud-provider
        gateway or a customer-registered federation issuer — acting without an
        Anthropic-provisioned account or service account.

        - `type: optional "federated_actor"`

          default: federated_actor

        - `provider: Aws or Azure or Gcp or Oidc`

          - `Aws object`

            Asserting party: the AWS account the organization is bound to.

            - `type: optional "aws"`

              default: aws

            - `account_id: string`

            - `signed_principal: string`

              The AWS-signed ARN of the IAM principal that requested the token.

          - `Azure object`

            Asserting party: the Azure subscription the organization is bound to.

            - `type: optional "azure"`

              default: azure

            - `subscription_id: string`

          - `Gcp object`

            Asserting party: the GCP project the organization is bound to.

            - `type: optional "gcp"`

              default: gcp

            - `project_number: string`

          - `Oidc object`

            Asserting party: a customer-registered OIDC federation issuer.

            - `type: optional "oidc"`

              default: oidc

            - `issuer: optional string or null`

              The federation issuer's URL. Null when the presented credential failed verification.

        - `ip_address: optional string or null`

        - `subject: optional string or null`

          The provider's verified identifier for the caller; its form depends on the provider.

        - `user_agent: optional string or null`

      - `AttestedDeviceActor object`

        An attested mobile device authenticated via Apple App Attest.

        - `type: optional "attested_device_actor"`

          default: attested_device_actor

        - `external_client_id: string`

        - `kid_hash: string`

        - `ip_address: optional string or null`

        - `user_agent: optional string or null`

    - `id: optional string`

      Unique identifier for the activity e.g. 'activity_abcd1234'

    - `created_at: optional string`

      When this activity occurred.

      format: date-time

    - `organization_id: optional string or null`

      Organization ID this activity is associated with

    - `organization_uuid: optional string or null`

      Organization UUID where the activity occurred. Null when the activity is not tied to an organization (for example, login and logout events or calls to the Compliance API).

  - `SessionShareAccessed object`

    Session share was accessed.

    - `type: optional "session_share_accessed"`

      default: session_share_accessed

    - `actor: APIActor or UserActor or UnauthenticatedUserActor or 9 more`

      - `APIActor object`

        - `type: optional "api_actor"`

          default: api_actor

        - `api_key_id: string`

        - `ip_address: string`

        - `user_agent: string`

      - `UserActor object`

        - `type: optional "user_actor"`

          default: user_actor

        - `email_address: string`

          format: email

        - `ip_address: string`

        - `user_agent: string`

        - `user_id: string`

      - `UnauthenticatedUserActor object`

        - `type: optional "unauthenticated_user_actor"`

          default: unauthenticated_user_actor

        - `ip_address: string`

        - `user_agent: string`

        - `unauthenticated_email_address: optional string or null`

          format: email

      - `AnthropicActor object`

        - `type: optional "anthropic_actor"`

          default: anthropic_actor

        - `email_address: optional string or null`

          format: email

      - `SystemActor object`

        Automated background processing performed by Anthropic systems, acting
        without a user or customer credential.

        - `type: optional "system_actor"`

          default: system_actor

        - `service: optional string or null`

          Name of the automated process that performed the action, when known.

      - `AgentActor object`

        An agent acting under its own identity rather than a user's.

        - `type: optional "agent_actor"`

          default: agent_actor

        - `agent_id: string`

          The agent's ID, such as "cagt_01HX...".

      - `AdminAPIKeyActor object`

        - `type: optional "admin_api_key_actor"`

          default: admin_api_key_actor

        - `admin_api_key_id: string`

        - `ip_address: string`

        - `user_agent: string`

      - `ServiceAccountActor object`

        - `type: optional "service_account_actor"`

          default: service_account_actor

        - `ip_address: string`

        - `service_account_id: string`

        - `user_agent: string`

      - `ScimDirectorySyncActor object`

        - `type: optional "scim_directory_sync_actor"`

          default: scim_directory_sync_actor

        - `directory_id: string`

        - `workos_event_id: string`

        - `idp_connection_type: optional string or null`

      - `FederatedIdentityActor object`

        A federated external workload authenticated via a verified OIDC token.

        Carries the verified issuer, subject, and audience claims from the
        presented JWT.

        - `type: optional "federated_identity_actor"`

          default: federated_identity_actor

        - `issuer: string`

        - `subject: string`

        - `audience: optional array of string`

        - `ip_address: optional string or null`

        - `user_agent: optional string or null`

      - `FederatedActor object`

        An external identity asserted by a trusted provider — a cloud-provider
        gateway or a customer-registered federation issuer — acting without an
        Anthropic-provisioned account or service account.

        - `type: optional "federated_actor"`

          default: federated_actor

        - `provider: Aws or Azure or Gcp or Oidc`

          - `Aws object`

            Asserting party: the AWS account the organization is bound to.

            - `type: optional "aws"`

              default: aws

            - `account_id: string`

            - `signed_principal: string`

              The AWS-signed ARN of the IAM principal that requested the token.

          - `Azure object`

            Asserting party: the Azure subscription the organization is bound to.

            - `type: optional "azure"`

              default: azure

            - `subscription_id: string`

          - `Gcp object`

            Asserting party: the GCP project the organization is bound to.

            - `type: optional "gcp"`

              default: gcp

            - `project_number: string`

          - `Oidc object`

            Asserting party: a customer-registered OIDC federation issuer.

            - `type: optional "oidc"`

              default: oidc

            - `issuer: optional string or null`

              The federation issuer's URL. Null when the presented credential failed verification.

        - `ip_address: optional string or null`

        - `subject: optional string or null`

          The provider's verified identifier for the caller; its form depends on the provider.

        - `user_agent: optional string or null`

      - `AttestedDeviceActor object`

        An attested mobile device authenticated via Apple App Attest.

        - `type: optional "attested_device_actor"`

          default: attested_device_actor

        - `external_client_id: string`

        - `kid_hash: string`

        - `ip_address: optional string or null`

        - `user_agent: optional string or null`

    - `id: optional string`

      Unique identifier for the activity e.g. 'activity_abcd1234'

    - `created_at: optional string`

      When this activity occurred.

      format: date-time

    - `organization_id: optional string or null`

      Organization ID this activity is associated with

    - `organization_uuid: optional string or null`

      Organization UUID where the activity occurred. Null when the activity is not tied to an organization (for example, login and logout events or calls to the Compliance API).

    - `share_id: optional string or null`

  - `SessionShareCreated object`

    Session share was created.

    - `type: optional "session_share_created"`

      default: session_share_created

    - `actor: APIActor or UserActor or UnauthenticatedUserActor or 9 more`

      - `APIActor object`

        - `type: optional "api_actor"`

          default: api_actor

        - `api_key_id: string`

        - `ip_address: string`

        - `user_agent: string`

      - `UserActor object`

        - `type: optional "user_actor"`

          default: user_actor

        - `email_address: string`

          format: email

        - `ip_address: string`

        - `user_agent: string`

        - `user_id: string`

      - `UnauthenticatedUserActor object`

        - `type: optional "unauthenticated_user_actor"`

          default: unauthenticated_user_actor

        - `ip_address: string`

        - `user_agent: string`

        - `unauthenticated_email_address: optional string or null`

          format: email

      - `AnthropicActor object`

        - `type: optional "anthropic_actor"`

          default: anthropic_actor

        - `email_address: optional string or null`

          format: email

      - `SystemActor object`

        Automated background processing performed by Anthropic systems, acting
        without a user or customer credential.

        - `type: optional "system_actor"`

          default: system_actor

        - `service: optional string or null`

          Name of the automated process that performed the action, when known.

      - `AgentActor object`

        An agent acting under its own identity rather than a user's.

        - `type: optional "agent_actor"`

          default: agent_actor

        - `agent_id: string`

          The agent's ID, such as "cagt_01HX...".

      - `AdminAPIKeyActor object`

        - `type: optional "admin_api_key_actor"`

          default: admin_api_key_actor

        - `admin_api_key_id: string`

        - `ip_address: string`

        - `user_agent: string`

      - `ServiceAccountActor object`

        - `type: optional "service_account_actor"`

          default: service_account_actor

        - `ip_address: string`

        - `service_account_id: string`

        - `user_agent: string`

      - `ScimDirectorySyncActor object`

        - `type: optional "scim_directory_sync_actor"`

          default: scim_directory_sync_actor

        - `directory_id: string`

        - `workos_event_id: string`

        - `idp_connection_type: optional string or null`

      - `FederatedIdentityActor object`

        A federated external workload authenticated via a verified OIDC token.

        Carries the verified issuer, subject, and audience claims from the
        presented JWT.

        - `type: optional "federated_identity_actor"`

          default: federated_identity_actor

        - `issuer: string`

        - `subject: string`

        - `audience: optional array of string`

        - `ip_address: optional string or null`

        - `user_agent: optional string or null`

      - `FederatedActor object`

        An external identity asserted by a trusted provider — a cloud-provider
        gateway or a customer-registered federation issuer — acting without an
        Anthropic-provisioned account or service account.

        - `type: optional "federated_actor"`

          default: federated_actor

        - `provider: Aws or Azure or Gcp or Oidc`

          - `Aws object`

            Asserting party: the AWS account the organization is bound to.

            - `type: optional "aws"`

              default: aws

            - `account_id: string`

            - `signed_principal: string`

              The AWS-signed ARN of the IAM principal that requested the token.

          - `Azure object`

            Asserting party: the Azure subscription the organization is bound to.

            - `type: optional "azure"`

              default: azure

            - `subscription_id: string`

          - `Gcp object`

            Asserting party: the GCP project the organization is bound to.

            - `type: optional "gcp"`

              default: gcp

            - `project_number: string`

          - `Oidc object`

            Asserting party: a customer-registered OIDC federation issuer.

            - `type: optional "oidc"`

              default: oidc

            - `issuer: optional string or null`

              The federation issuer's URL. Null when the presented credential failed verification.

        - `ip_address: optional string or null`

        - `subject: optional string or null`

          The provider's verified identifier for the caller; its form depends on the provider.

        - `user_agent: optional string or null`

      - `AttestedDeviceActor object`

        An attested mobile device authenticated via Apple App Attest.

        - `type: optional "attested_device_actor"`

          default: attested_device_actor

        - `external_client_id: string`

        - `kid_hash: string`

        - `ip_address: optional string or null`

        - `user_agent: optional string or null`

    - `id: optional string`

      Unique identifier for the activity e.g. 'activity_abcd1234'

    - `access_level: optional string or null`

      Access level granted for the share.

    - `created_at: optional string`

      When this activity occurred.

      format: date-time

    - `organization_id: optional string or null`

      Organization ID this activity is associated with

    - `organization_uuid: optional string or null`

      Organization UUID where the activity occurred. Null when the activity is not tied to an organization (for example, login and logout events or calls to the Compliance API).

    - `share_id: optional string or null`

  - `SessionShareRevoked object`

    Session share was revoked.

    - `type: optional "session_share_revoked"`

      default: session_share_revoked

    - `actor: APIActor or UserActor or UnauthenticatedUserActor or 9 more`

      - `APIActor object`

        - `type: optional "api_actor"`

          default: api_actor

        - `api_key_id: string`

        - `ip_address: string`

        - `user_agent: string`

      - `UserActor object`

        - `type: optional "user_actor"`

          default: user_actor

        - `email_address: string`

          format: email

        - `ip_address: string`

        - `user_agent: string`

        - `user_id: string`

      - `UnauthenticatedUserActor object`

        - `type: optional "unauthenticated_user_actor"`

          default: unauthenticated_user_actor

        - `ip_address: string`

        - `user_agent: string`

        - `unauthenticated_email_address: optional string or null`

          format: email

      - `AnthropicActor object`

        - `type: optional "anthropic_actor"`

          default: anthropic_actor

        - `email_address: optional string or null`

          format: email

      - `SystemActor object`

        Automated background processing performed by Anthropic systems, acting
        without a user or customer credential.

        - `type: optional "system_actor"`

          default: system_actor

        - `service: optional string or null`

          Name of the automated process that performed the action, when known.

      - `AgentActor object`

        An agent acting under its own identity rather than a user's.

        - `type: optional "agent_actor"`

          default: agent_actor

        - `agent_id: string`

          The agent's ID, such as "cagt_01HX...".

      - `AdminAPIKeyActor object`

        - `type: optional "admin_api_key_actor"`

          default: admin_api_key_actor

        - `admin_api_key_id: string`

        - `ip_address: string`

        - `user_agent: string`

      - `ServiceAccountActor object`

        - `type: optional "service_account_actor"`

          default: service_account_actor

        - `ip_address: string`

        - `service_account_id: string`

        - `user_agent: string`

      - `ScimDirectorySyncActor object`

        - `type: optional "scim_directory_sync_actor"`

          default: scim_directory_sync_actor

        - `directory_id: string`

        - `workos_event_id: string`

        - `idp_connection_type: optional string or null`

      - `FederatedIdentityActor object`

        A federated external workload authenticated via a verified OIDC token.

        Carries the verified issuer, subject, and audience claims from the
        presented JWT.

        - `type: optional "federated_identity_actor"`

          default: federated_identity_actor

        - `issuer: string`

        - `subject: string`

        - `audience: optional array of string`

        - `ip_address: optional string or null`

        - `user_agent: optional string or null`

      - `FederatedActor object`

        An external identity asserted by a trusted provider — a cloud-provider
        gateway or a customer-registered federation issuer — acting without an
        Anthropic-provisioned account or service account.

        - `type: optional "federated_actor"`

          default: federated_actor

        - `provider: Aws or Azure or Gcp or Oidc`

          - `Aws object`

            Asserting party: the AWS account the organization is bound to.

            - `type: optional "aws"`

              default: aws

            - `account_id: string`

            - `signed_principal: string`

              The AWS-signed ARN of the IAM principal that requested the token.

          - `Azure object`

            Asserting party: the Azure subscription the organization is bound to.

            - `type: optional "azure"`

              default: azure

            - `subscription_id: string`

          - `Gcp object`

            Asserting party: the GCP project the organization is bound to.

            - `type: optional "gcp"`

              default: gcp

            - `project_number: string`

          - `Oidc object`

            Asserting party: a customer-registered OIDC federation issuer.

            - `type: optional "oidc"`

              default: oidc

            - `issuer: optional string or null`

              The federation issuer's URL. Null when the presented credential failed verification.

        - `ip_address: optional string or null`

        - `subject: optional string or null`

          The provider's verified identifier for the caller; its form depends on the provider.

        - `user_agent: optional string or null`

      - `AttestedDeviceActor object`

        An attested mobile device authenticated via Apple App Attest.

        - `type: optional "attested_device_actor"`

          default: attested_device_actor

        - `external_client_id: string`

        - `kid_hash: string`

        - `ip_address: optional string or null`

        - `user_agent: optional string or null`

    - `id: optional string`

      Unique identifier for the activity e.g. 'activity_abcd1234'

    - `created_at: optional string`

      When this activity occurred.

      format: date-time

    - `organization_id: optional string or null`

      Organization ID this activity is associated with

    - `organization_uuid: optional string or null`

      Organization UUID where the activity occurred. Null when the activity is not tied to an organization (for example, login and logout events or calls to the Compliance API).

    - `reason: optional string or null`

      Why the share was revoked.

    - `share_id: optional string or null`

  - `ClaudeSkillCreated object`

    Skill was created.

    For a skill that works as a plugin, claude_plugin_created is recorded
    instead.

    - `type: optional "claude_skill_created"`

      default: claude_skill_created

    - `actor: APIActor or UserActor or UnauthenticatedUserActor or 9 more`

      - `APIActor object`

        - `type: optional "api_actor"`

          default: api_actor

        - `api_key_id: string`

        - `ip_address: string`

        - `user_agent: string`

      - `UserActor object`

        - `type: optional "user_actor"`

          default: user_actor

        - `email_address: string`

          format: email

        - `ip_address: string`

        - `user_agent: string`

        - `user_id: string`

      - `UnauthenticatedUserActor object`

        - `type: optional "unauthenticated_user_actor"`

          default: unauthenticated_user_actor

        - `ip_address: string`

        - `user_agent: string`

        - `unauthenticated_email_address: optional string or null`

          format: email

      - `AnthropicActor object`

        - `type: optional "anthropic_actor"`

          default: anthropic_actor

        - `email_address: optional string or null`

          format: email

      - `SystemActor object`

        Automated background processing performed by Anthropic systems, acting
        without a user or customer credential.

        - `type: optional "system_actor"`

          default: system_actor

        - `service: optional string or null`

          Name of the automated process that performed the action, when known.

      - `AgentActor object`

        An agent acting under its own identity rather than a user's.

        - `type: optional "agent_actor"`

          default: agent_actor

        - `agent_id: string`

          The agent's ID, such as "cagt_01HX...".

      - `AdminAPIKeyActor object`

        - `type: optional "admin_api_key_actor"`

          default: admin_api_key_actor

        - `admin_api_key_id: string`

        - `ip_address: string`

        - `user_agent: string`

      - `ServiceAccountActor object`

        - `type: optional "service_account_actor"`

          default: service_account_actor

        - `ip_address: string`

        - `service_account_id: string`

        - `user_agent: string`

      - `ScimDirectorySyncActor object`

        - `type: optional "scim_directory_sync_actor"`

          default: scim_directory_sync_actor

        - `directory_id: string`

        - `workos_event_id: string`

        - `idp_connection_type: optional string or null`

      - `FederatedIdentityActor object`

        A federated external workload authenticated via a verified OIDC token.

        Carries the verified issuer, subject, and audience claims from the
        presented JWT.

        - `type: optional "federated_identity_actor"`

          default: federated_identity_actor

        - `issuer: string`

        - `subject: string`

        - `audience: optional array of string`

        - `ip_address: optional string or null`

        - `user_agent: optional string or null`

      - `FederatedActor object`

        An external identity asserted by a trusted provider — a cloud-provider
        gateway or a customer-registered federation issuer — acting without an
        Anthropic-provisioned account or service account.

        - `type: optional "federated_actor"`

          default: federated_actor

        - `provider: Aws or Azure or Gcp or Oidc`

          - `Aws object`

            Asserting party: the AWS account the organization is bound to.

            - `type: optional "aws"`

              default: aws

            - `account_id: string`

            - `signed_principal: string`

              The AWS-signed ARN of the IAM principal that requested the token.

          - `Azure object`

            Asserting party: the Azure subscription the organization is bound to.

            - `type: optional "azure"`

              default: azure

            - `subscription_id: string`

          - `Gcp object`

            Asserting party: the GCP project the organization is bound to.

            - `type: optional "gcp"`

              default: gcp

            - `project_number: string`

          - `Oidc object`

            Asserting party: a customer-registered OIDC federation issuer.

            - `type: optional "oidc"`

              default: oidc

            - `issuer: optional string or null`

              The federation issuer's URL. Null when the presented credential failed verification.

        - `ip_address: optional string or null`

        - `subject: optional string or null`

          The provider's verified identifier for the caller; its form depends on the provider.

        - `user_agent: optional string or null`

      - `AttestedDeviceActor object`

        An attested mobile device authenticated via Apple App Attest.

        - `type: optional "attested_device_actor"`

          default: attested_device_actor

        - `external_client_id: string`

        - `kid_hash: string`

        - `ip_address: optional string or null`

        - `user_agent: optional string or null`

    - `id: optional string`

      Unique identifier for the activity e.g. 'activity_abcd1234'

    - `created_at: optional string`

      When this activity occurred.

      format: date-time

    - `organization_id: optional string or null`

      Organization ID this activity is associated with

    - `organization_uuid: optional string or null`

      Organization UUID where the activity occurred. Null when the activity is not tied to an organization (for example, login and logout events or calls to the Compliance API).

    - `owner_user_id: optional string or null`

      The member who owns the skill; unset for an organization-owned skill.

    - `scope: optional "organization" or "personal" or "unspecified" or null`

      Whether the skill is the member's own or the organization's.

      - `"organization"`

      - `"personal"`

      - `"unspecified"`

    - `skill_id: optional string or null`

    - `skill_name: optional string or null`

    - `skill_version: optional string or null`

      Version of the skill that was created.

  - `ClaudeSkillDeleted object`

    Skill was deleted.

    For a skill that works as a plugin, claude_plugin_deleted is recorded
    instead.

    - `type: optional "claude_skill_deleted"`

      default: claude_skill_deleted

    - `actor: APIActor or UserActor or UnauthenticatedUserActor or 9 more`

      - `APIActor object`

        - `type: optional "api_actor"`

          default: api_actor

        - `api_key_id: string`

        - `ip_address: string`

        - `user_agent: string`

      - `UserActor object`

        - `type: optional "user_actor"`

          default: user_actor

        - `email_address: string`

          format: email

        - `ip_address: string`

        - `user_agent: string`

        - `user_id: string`

      - `UnauthenticatedUserActor object`

        - `type: optional "unauthenticated_user_actor"`

          default: unauthenticated_user_actor

        - `ip_address: string`

        - `user_agent: string`

        - `unauthenticated_email_address: optional string or null`

          format: email

      - `AnthropicActor object`

        - `type: optional "anthropic_actor"`

          default: anthropic_actor

        - `email_address: optional string or null`

          format: email

      - `SystemActor object`

        Automated background processing performed by Anthropic systems, acting
        without a user or customer credential.

        - `type: optional "system_actor"`

          default: system_actor

        - `service: optional string or null`

          Name of the automated process that performed the action, when known.

      - `AgentActor object`

        An agent acting under its own identity rather than a user's.

        - `type: optional "agent_actor"`

          default: agent_actor

        - `agent_id: string`

          The agent's ID, such as "cagt_01HX...".

      - `AdminAPIKeyActor object`

        - `type: optional "admin_api_key_actor"`

          default: admin_api_key_actor

        - `admin_api_key_id: string`

        - `ip_address: string`

        - `user_agent: string`

      - `ServiceAccountActor object`

        - `type: optional "service_account_actor"`

          default: service_account_actor

        - `ip_address: string`

        - `service_account_id: string`

        - `user_agent: string`

      - `ScimDirectorySyncActor object`

        - `type: optional "scim_directory_sync_actor"`

          default: scim_directory_sync_actor

        - `directory_id: string`

        - `workos_event_id: string`

        - `idp_connection_type: optional string or null`

      - `FederatedIdentityActor object`

        A federated external workload authenticated via a verified OIDC token.

        Carries the verified issuer, subject, and audience claims from the
        presented JWT.

        - `type: optional "federated_identity_actor"`

          default: federated_identity_actor

        - `issuer: string`

        - `subject: string`

        - `audience: optional array of string`

        - `ip_address: optional string or null`

        - `user_agent: optional string or null`

      - `FederatedActor object`

        An external identity asserted by a trusted provider — a cloud-provider
        gateway or a customer-registered federation issuer — acting without an
        Anthropic-provisioned account or service account.

        - `type: optional "federated_actor"`

          default: federated_actor

        - `provider: Aws or Azure or Gcp or Oidc`

          - `Aws object`

            Asserting party: the AWS account the organization is bound to.

            - `type: optional "aws"`

              default: aws

            - `account_id: string`

            - `signed_principal: string`

              The AWS-signed ARN of the IAM principal that requested the token.

          - `Azure object`

            Asserting party: the Azure subscription the organization is bound to.

            - `type: optional "azure"`

              default: azure

            - `subscription_id: string`

          - `Gcp object`

            Asserting party: the GCP project the organization is bound to.

            - `type: optional "gcp"`

              default: gcp

            - `project_number: string`

          - `Oidc object`

            Asserting party: a customer-registered OIDC federation issuer.

            - `type: optional "oidc"`

              default: oidc

            - `issuer: optional string or null`

              The federation issuer's URL. Null when the presented credential failed verification.

        - `ip_address: optional string or null`

        - `subject: optional string or null`

          The provider's verified identifier for the caller; its form depends on the provider.

        - `user_agent: optional string or null`

      - `AttestedDeviceActor object`

        An attested mobile device authenticated via Apple App Attest.

        - `type: optional "attested_device_actor"`

          default: attested_device_actor

        - `external_client_id: string`

        - `kid_hash: string`

        - `ip_address: optional string or null`

        - `user_agent: optional string or null`

    - `id: optional string`

      Unique identifier for the activity e.g. 'activity_abcd1234'

    - `created_at: optional string`

      When this activity occurred.

      format: date-time

    - `deleted_version_ids: optional array of string`

    - `organization_id: optional string or null`

      Organization ID this activity is associated with

    - `organization_uuid: optional string or null`

      Organization UUID where the activity occurred. Null when the activity is not tied to an organization (for example, login and logout events or calls to the Compliance API).

    - `owner_user_id: optional string or null`

      The member who owns the skill; unset for an organization-owned skill.

    - `scope: optional "organization" or "personal" or "unspecified" or null`

      Whether the skill is the member's own or the organization's.

      - `"organization"`

      - `"personal"`

      - `"unspecified"`

    - `skill_id: optional string or null`

    - `skill_name: optional string or null`

    - `skill_version: optional string or null`

      Latest version of the skill when it was deleted.

    - `versions_deleted: optional number or null`

      Set when the deletion removed the skill's versions in the same request (the public API's cascading skill delete): one consolidated record of what went with the skill, reconcilable against earlier version-created records, rather than one version-deleted activity per row. versions_deleted is the exact count; deleted_version_ids lists at most the newest 1000 (truncated when versions_deleted exceeds its length).

  - `ClaudeSkillDisabled object`

    User disabled a skill for their account.

    For a skill that works as a plugin, claude_plugin_disabled is recorded
    instead.

    - `type: optional "claude_skill_disabled"`

      default: claude_skill_disabled

    - `actor: APIActor or UserActor or UnauthenticatedUserActor or 9 more`

      - `APIActor object`

        - `type: optional "api_actor"`

          default: api_actor

        - `api_key_id: string`

        - `ip_address: string`

        - `user_agent: string`

      - `UserActor object`

        - `type: optional "user_actor"`

          default: user_actor

        - `email_address: string`

          format: email

        - `ip_address: string`

        - `user_agent: string`

        - `user_id: string`

      - `UnauthenticatedUserActor object`

        - `type: optional "unauthenticated_user_actor"`

          default: unauthenticated_user_actor

        - `ip_address: string`

        - `user_agent: string`

        - `unauthenticated_email_address: optional string or null`

          format: email

      - `AnthropicActor object`

        - `type: optional "anthropic_actor"`

          default: anthropic_actor

        - `email_address: optional string or null`

          format: email

      - `SystemActor object`

        Automated background processing performed by Anthropic systems, acting
        without a user or customer credential.

        - `type: optional "system_actor"`

          default: system_actor

        - `service: optional string or null`

          Name of the automated process that performed the action, when known.

      - `AgentActor object`

        An agent acting under its own identity rather than a user's.

        - `type: optional "agent_actor"`

          default: agent_actor

        - `agent_id: string`

          The agent's ID, such as "cagt_01HX...".

      - `AdminAPIKeyActor object`

        - `type: optional "admin_api_key_actor"`

          default: admin_api_key_actor

        - `admin_api_key_id: string`

        - `ip_address: string`

        - `user_agent: string`

      - `ServiceAccountActor object`

        - `type: optional "service_account_actor"`

          default: service_account_actor

        - `ip_address: string`

        - `service_account_id: string`

        - `user_agent: string`

      - `ScimDirectorySyncActor object`

        - `type: optional "scim_directory_sync_actor"`

          default: scim_directory_sync_actor

        - `directory_id: string`

        - `workos_event_id: string`

        - `idp_connection_type: optional string or null`

      - `FederatedIdentityActor object`

        A federated external workload authenticated via a verified OIDC token.

        Carries the verified issuer, subject, and audience claims from the
        presented JWT.

        - `type: optional "federated_identity_actor"`

          default: federated_identity_actor

        - `issuer: string`

        - `subject: string`

        - `audience: optional array of string`

        - `ip_address: optional string or null`

        - `user_agent: optional string or null`

      - `FederatedActor object`

        An external identity asserted by a trusted provider — a cloud-provider
        gateway or a customer-registered federation issuer — acting without an
        Anthropic-provisioned account or service account.

        - `type: optional "federated_actor"`

          default: federated_actor

        - `provider: Aws or Azure or Gcp or Oidc`

          - `Aws object`

            Asserting party: the AWS account the organization is bound to.

            - `type: optional "aws"`

              default: aws

            - `account_id: string`

            - `signed_principal: string`

              The AWS-signed ARN of the IAM principal that requested the token.

          - `Azure object`

            Asserting party: the Azure subscription the organization is bound to.

            - `type: optional "azure"`

              default: azure

            - `subscription_id: string`

          - `Gcp object`

            Asserting party: the GCP project the organization is bound to.

            - `type: optional "gcp"`

              default: gcp

            - `project_number: string`

          - `Oidc object`

            Asserting party: a customer-registered OIDC federation issuer.

            - `type: optional "oidc"`

              default: oidc

            - `issuer: optional string or null`

              The federation issuer's URL. Null when the presented credential failed verification.

        - `ip_address: optional string or null`

        - `subject: optional string or null`

          The provider's verified identifier for the caller; its form depends on the provider.

        - `user_agent: optional string or null`

      - `AttestedDeviceActor object`

        An attested mobile device authenticated via Apple App Attest.

        - `type: optional "attested_device_actor"`

          default: attested_device_actor

        - `external_client_id: string`

        - `kid_hash: string`

        - `ip_address: optional string or null`

        - `user_agent: optional string or null`

    - `id: optional string`

      Unique identifier for the activity e.g. 'activity_abcd1234'

    - `created_at: optional string`

      When this activity occurred.

      format: date-time

    - `organization_id: optional string or null`

      Organization ID this activity is associated with

    - `organization_uuid: optional string or null`

      Organization UUID where the activity occurred. Null when the activity is not tied to an organization (for example, login and logout events or calls to the Compliance API).

    - `skill_id: optional string or null`

    - `skill_name: optional string or null`

  - `ClaudeSkillEnabled object`

    User enabled a skill for their account.

    For a skill that works as a plugin, claude_plugin_enabled is recorded
    instead.

    - `type: optional "claude_skill_enabled"`

      default: claude_skill_enabled

    - `actor: APIActor or UserActor or UnauthenticatedUserActor or 9 more`

      - `APIActor object`

        - `type: optional "api_actor"`

          default: api_actor

        - `api_key_id: string`

        - `ip_address: string`

        - `user_agent: string`

      - `UserActor object`

        - `type: optional "user_actor"`

          default: user_actor

        - `email_address: string`

          format: email

        - `ip_address: string`

        - `user_agent: string`

        - `user_id: string`

      - `UnauthenticatedUserActor object`

        - `type: optional "unauthenticated_user_actor"`

          default: unauthenticated_user_actor

        - `ip_address: string`

        - `user_agent: string`

        - `unauthenticated_email_address: optional string or null`

          format: email

      - `AnthropicActor object`

        - `type: optional "anthropic_actor"`

          default: anthropic_actor

        - `email_address: optional string or null`

          format: email

      - `SystemActor object`

        Automated background processing performed by Anthropic systems, acting
        without a user or customer credential.

        - `type: optional "system_actor"`

          default: system_actor

        - `service: optional string or null`

          Name of the automated process that performed the action, when known.

      - `AgentActor object`

        An agent acting under its own identity rather than a user's.

        - `type: optional "agent_actor"`

          default: agent_actor

        - `agent_id: string`

          The agent's ID, such as "cagt_01HX...".

      - `AdminAPIKeyActor object`

        - `type: optional "admin_api_key_actor"`

          default: admin_api_key_actor

        - `admin_api_key_id: string`

        - `ip_address: string`

        - `user_agent: string`

      - `ServiceAccountActor object`

        - `type: optional "service_account_actor"`

          default: service_account_actor

        - `ip_address: string`

        - `service_account_id: string`

        - `user_agent: string`

      - `ScimDirectorySyncActor object`

        - `type: optional "scim_directory_sync_actor"`

          default: scim_directory_sync_actor

        - `directory_id: string`

        - `workos_event_id: string`

        - `idp_connection_type: optional string or null`

      - `FederatedIdentityActor object`

        A federated external workload authenticated via a verified OIDC token.

        Carries the verified issuer, subject, and audience claims from the
        presented JWT.

        - `type: optional "federated_identity_actor"`

          default: federated_identity_actor

        - `issuer: string`

        - `subject: string`

        - `audience: optional array of string`

        - `ip_address: optional string or null`

        - `user_agent: optional string or null`

      - `FederatedActor object`

        An external identity asserted by a trusted provider — a cloud-provider
        gateway or a customer-registered federation issuer — acting without an
        Anthropic-provisioned account or service account.

        - `type: optional "federated_actor"`

          default: federated_actor

        - `provider: Aws or Azure or Gcp or Oidc`

          - `Aws object`

            Asserting party: the AWS account the organization is bound to.

            - `type: optional "aws"`

              default: aws

            - `account_id: string`

            - `signed_principal: string`

              The AWS-signed ARN of the IAM principal that requested the token.

          - `Azure object`

            Asserting party: the Azure subscription the organization is bound to.

            - `type: optional "azure"`

              default: azure

            - `subscription_id: string`

          - `Gcp object`

            Asserting party: the GCP project the organization is bound to.

            - `type: optional "gcp"`

              default: gcp

            - `project_number: string`

          - `Oidc object`

            Asserting party: a customer-registered OIDC federation issuer.

            - `type: optional "oidc"`

              default: oidc

            - `issuer: optional string or null`

              The federation issuer's URL. Null when the presented credential failed verification.

        - `ip_address: optional string or null`

        - `subject: optional string or null`

          The provider's verified identifier for the caller; its form depends on the provider.

        - `user_agent: optional string or null`

      - `AttestedDeviceActor object`

        An attested mobile device authenticated via Apple App Attest.

        - `type: optional "attested_device_actor"`

          default: attested_device_actor

        - `external_client_id: string`

        - `kid_hash: string`

        - `ip_address: optional string or null`

        - `user_agent: optional string or null`

    - `id: optional string`

      Unique identifier for the activity e.g. 'activity_abcd1234'

    - `created_at: optional string`

      When this activity occurred.

      format: date-time

    - `organization_id: optional string or null`

      Organization ID this activity is associated with

    - `organization_uuid: optional string or null`

      Organization UUID where the activity occurred. Null when the activity is not tied to an organization (for example, login and logout events or calls to the Compliance API).

    - `skill_id: optional string or null`

    - `skill_name: optional string or null`

  - `ClaudeSkillReplaced object`

    Skill was replaced.

    For a skill that works as a plugin, claude_plugin_version_created is
    recorded instead.

    - `type: optional "claude_skill_replaced"`

      default: claude_skill_replaced

    - `actor: APIActor or UserActor or UnauthenticatedUserActor or 9 more`

      - `APIActor object`

        - `type: optional "api_actor"`

          default: api_actor

        - `api_key_id: string`

        - `ip_address: string`

        - `user_agent: string`

      - `UserActor object`

        - `type: optional "user_actor"`

          default: user_actor

        - `email_address: string`

          format: email

        - `ip_address: string`

        - `user_agent: string`

        - `user_id: string`

      - `UnauthenticatedUserActor object`

        - `type: optional "unauthenticated_user_actor"`

          default: unauthenticated_user_actor

        - `ip_address: string`

        - `user_agent: string`

        - `unauthenticated_email_address: optional string or null`

          format: email

      - `AnthropicActor object`

        - `type: optional "anthropic_actor"`

          default: anthropic_actor

        - `email_address: optional string or null`

          format: email

      - `SystemActor object`

        Automated background processing performed by Anthropic systems, acting
        without a user or customer credential.

        - `type: optional "system_actor"`

          default: system_actor

        - `service: optional string or null`

          Name of the automated process that performed the action, when known.

      - `AgentActor object`

        An agent acting under its own identity rather than a user's.

        - `type: optional "agent_actor"`

          default: agent_actor

        - `agent_id: string`

          The agent's ID, such as "cagt_01HX...".

      - `AdminAPIKeyActor object`

        - `type: optional "admin_api_key_actor"`

          default: admin_api_key_actor

        - `admin_api_key_id: string`

        - `ip_address: string`

        - `user_agent: string`

      - `ServiceAccountActor object`

        - `type: optional "service_account_actor"`

          default: service_account_actor

        - `ip_address: string`

        - `service_account_id: string`

        - `user_agent: string`

      - `ScimDirectorySyncActor object`

        - `type: optional "scim_directory_sync_actor"`

          default: scim_directory_sync_actor

        - `directory_id: string`

        - `workos_event_id: string`

        - `idp_connection_type: optional string or null`

      - `FederatedIdentityActor object`

        A federated external workload authenticated via a verified OIDC token.

        Carries the verified issuer, subject, and audience claims from the
        presented JWT.

        - `type: optional "federated_identity_actor"`

          default: federated_identity_actor

        - `issuer: string`

        - `subject: string`

        - `audience: optional array of string`

        - `ip_address: optional string or null`

        - `user_agent: optional string or null`

      - `FederatedActor object`

        An external identity asserted by a trusted provider — a cloud-provider
        gateway or a customer-registered federation issuer — acting without an
        Anthropic-provisioned account or service account.

        - `type: optional "federated_actor"`

          default: federated_actor

        - `provider: Aws or Azure or Gcp or Oidc`

          - `Aws object`

            Asserting party: the AWS account the organization is bound to.

            - `type: optional "aws"`

              default: aws

            - `account_id: string`

            - `signed_principal: string`

              The AWS-signed ARN of the IAM principal that requested the token.

          - `Azure object`

            Asserting party: the Azure subscription the organization is bound to.

            - `type: optional "azure"`

              default: azure

            - `subscription_id: string`

          - `Gcp object`

            Asserting party: the GCP project the organization is bound to.

            - `type: optional "gcp"`

              default: gcp

            - `project_number: string`

          - `Oidc object`

            Asserting party: a customer-registered OIDC federation issuer.

            - `type: optional "oidc"`

              default: oidc

            - `issuer: optional string or null`

              The federation issuer's URL. Null when the presented credential failed verification.

        - `ip_address: optional string or null`

        - `subject: optional string or null`

          The provider's verified identifier for the caller; its form depends on the provider.

        - `user_agent: optional string or null`

      - `AttestedDeviceActor object`

        An attested mobile device authenticated via Apple App Attest.

        - `type: optional "attested_device_actor"`

          default: attested_device_actor

        - `external_client_id: string`

        - `kid_hash: string`

        - `ip_address: optional string or null`

        - `user_agent: optional string or null`

    - `id: optional string`

      Unique identifier for the activity e.g. 'activity_abcd1234'

    - `created_at: optional string`

      When this activity occurred.

      format: date-time

    - `organization_id: optional string or null`

      Organization ID this activity is associated with

    - `organization_uuid: optional string or null`

      Organization UUID where the activity occurred. Null when the activity is not tied to an organization (for example, login and logout events or calls to the Compliance API).

    - `owner_user_id: optional string or null`

      The member who owns the skill; unset for an organization-owned skill.

    - `scope: optional "organization" or "personal" or "unspecified" or null`

      Whether the skill is the member's own or the organization's.

      - `"organization"`

      - `"personal"`

      - `"unspecified"`

    - `skill_id: optional string or null`

    - `skill_name: optional string or null`

    - `skill_version: optional string or null`

      Version of the skill after it was replaced.

  - `ClaudeSkillSecurityScanCompleted object`

    A security scan of a skill completed and produced a verdict.

    For a skill that works as a plugin, claude_plugin_security_scan_completed
    is recorded instead.

    - `type: optional "claude_skill_security_scan_completed"`

      default: claude_skill_security_scan_completed

    - `actor: APIActor or UserActor or UnauthenticatedUserActor or 9 more`

      - `APIActor object`

        - `type: optional "api_actor"`

          default: api_actor

        - `api_key_id: string`

        - `ip_address: string`

        - `user_agent: string`

      - `UserActor object`

        - `type: optional "user_actor"`

          default: user_actor

        - `email_address: string`

          format: email

        - `ip_address: string`

        - `user_agent: string`

        - `user_id: string`

      - `UnauthenticatedUserActor object`

        - `type: optional "unauthenticated_user_actor"`

          default: unauthenticated_user_actor

        - `ip_address: string`

        - `user_agent: string`

        - `unauthenticated_email_address: optional string or null`

          format: email

      - `AnthropicActor object`

        - `type: optional "anthropic_actor"`

          default: anthropic_actor

        - `email_address: optional string or null`

          format: email

      - `SystemActor object`

        Automated background processing performed by Anthropic systems, acting
        without a user or customer credential.

        - `type: optional "system_actor"`

          default: system_actor

        - `service: optional string or null`

          Name of the automated process that performed the action, when known.

      - `AgentActor object`

        An agent acting under its own identity rather than a user's.

        - `type: optional "agent_actor"`

          default: agent_actor

        - `agent_id: string`

          The agent's ID, such as "cagt_01HX...".

      - `AdminAPIKeyActor object`

        - `type: optional "admin_api_key_actor"`

          default: admin_api_key_actor

        - `admin_api_key_id: string`

        - `ip_address: string`

        - `user_agent: string`

      - `ServiceAccountActor object`

        - `type: optional "service_account_actor"`

          default: service_account_actor

        - `ip_address: string`

        - `service_account_id: string`

        - `user_agent: string`

      - `ScimDirectorySyncActor object`

        - `type: optional "scim_directory_sync_actor"`

          default: scim_directory_sync_actor

        - `directory_id: string`

        - `workos_event_id: string`

        - `idp_connection_type: optional string or null`

      - `FederatedIdentityActor object`

        A federated external workload authenticated via a verified OIDC token.

        Carries the verified issuer, subject, and audience claims from the
        presented JWT.

        - `type: optional "federated_identity_actor"`

          default: federated_identity_actor

        - `issuer: string`

        - `subject: string`

        - `audience: optional array of string`

        - `ip_address: optional string or null`

        - `user_agent: optional string or null`

      - `FederatedActor object`

        An external identity asserted by a trusted provider — a cloud-provider
        gateway or a customer-registered federation issuer — acting without an
        Anthropic-provisioned account or service account.

        - `type: optional "federated_actor"`

          default: federated_actor

        - `provider: Aws or Azure or Gcp or Oidc`

          - `Aws object`

            Asserting party: the AWS account the organization is bound to.

            - `type: optional "aws"`

              default: aws

            - `account_id: string`

            - `signed_principal: string`

              The AWS-signed ARN of the IAM principal that requested the token.

          - `Azure object`

            Asserting party: the Azure subscription the organization is bound to.

            - `type: optional "azure"`

              default: azure

            - `subscription_id: string`

          - `Gcp object`

            Asserting party: the GCP project the organization is bound to.

            - `type: optional "gcp"`

              default: gcp

            - `project_number: string`

          - `Oidc object`

            Asserting party: a customer-registered OIDC federation issuer.

            - `type: optional "oidc"`

              default: oidc

            - `issuer: optional string or null`

              The federation issuer's URL. Null when the presented credential failed verification.

        - `ip_address: optional string or null`

        - `subject: optional string or null`

          The provider's verified identifier for the caller; its form depends on the provider.

        - `user_agent: optional string or null`

      - `AttestedDeviceActor object`

        An attested mobile device authenticated via Apple App Attest.

        - `type: optional "attested_device_actor"`

          default: attested_device_actor

        - `external_client_id: string`

        - `kid_hash: string`

        - `ip_address: optional string or null`

        - `user_agent: optional string or null`

    - `scan_id: string`

      Identifier of the security scan.

    - `verdict: "fail" or "pass" or "unknown" or 2 more`

      Verdict the scan produced.

      - `"fail"`

      - `"pass"`

      - `"unknown"`

      - `"unspecified"`

      - `"warn"`

    - `id: optional string`

      Unique identifier for the activity e.g. 'activity_abcd1234'

    - `created_at: optional string`

      When this activity occurred.

      format: date-time

    - `organization_id: optional string or null`

      Organization ID this activity is associated with

    - `organization_uuid: optional string or null`

      Organization UUID where the activity occurred. Null when the activity is not tied to an organization (for example, login and logout events or calls to the Compliance API).

    - `skill_id: optional string or null`

      Identifier of the skill that was scanned.

    - `skill_name: optional string or null`

      Name of the skill that was scanned.

    - `skill_version: optional string or null`

      Version of the skill that was scanned.

  - `SlackWorkspaceClaimRevoked object`

    A Slack workspace or Enterprise Grid organization was disconnected from the organization for Claude in Slack.

    - `type: optional "slack_workspace_claim_revoked"`

      default: slack_workspace_claim_revoked

    - `actor: APIActor or UserActor or UnauthenticatedUserActor or 9 more`

      - `APIActor object`

        - `type: optional "api_actor"`

          default: api_actor

        - `api_key_id: string`

        - `ip_address: string`

        - `user_agent: string`

      - `UserActor object`

        - `type: optional "user_actor"`

          default: user_actor

        - `email_address: string`

          format: email

        - `ip_address: string`

        - `user_agent: string`

        - `user_id: string`

      - `UnauthenticatedUserActor object`

        - `type: optional "unauthenticated_user_actor"`

          default: unauthenticated_user_actor

        - `ip_address: string`

        - `user_agent: string`

        - `unauthenticated_email_address: optional string or null`

          format: email

      - `AnthropicActor object`

        - `type: optional "anthropic_actor"`

          default: anthropic_actor

        - `email_address: optional string or null`

          format: email

      - `SystemActor object`

        Automated background processing performed by Anthropic systems, acting
        without a user or customer credential.

        - `type: optional "system_actor"`

          default: system_actor

        - `service: optional string or null`

          Name of the automated process that performed the action, when known.

      - `AgentActor object`

        An agent acting under its own identity rather than a user's.

        - `type: optional "agent_actor"`

          default: agent_actor

        - `agent_id: string`

          The agent's ID, such as "cagt_01HX...".

      - `AdminAPIKeyActor object`

        - `type: optional "admin_api_key_actor"`

          default: admin_api_key_actor

        - `admin_api_key_id: string`

        - `ip_address: string`

        - `user_agent: string`

      - `ServiceAccountActor object`

        - `type: optional "service_account_actor"`

          default: service_account_actor

        - `ip_address: string`

        - `service_account_id: string`

        - `user_agent: string`

      - `ScimDirectorySyncActor object`

        - `type: optional "scim_directory_sync_actor"`

          default: scim_directory_sync_actor

        - `directory_id: string`

        - `workos_event_id: string`

        - `idp_connection_type: optional string or null`

      - `FederatedIdentityActor object`

        A federated external workload authenticated via a verified OIDC token.

        Carries the verified issuer, subject, and audience claims from the
        presented JWT.

        - `type: optional "federated_identity_actor"`

          default: federated_identity_actor

        - `issuer: string`

        - `subject: string`

        - `audience: optional array of string`

        - `ip_address: optional string or null`

        - `user_agent: optional string or null`

      - `FederatedActor object`

        An external identity asserted by a trusted provider — a cloud-provider
        gateway or a customer-registered federation issuer — acting without an
        Anthropic-provisioned account or service account.

        - `type: optional "federated_actor"`

          default: federated_actor

        - `provider: Aws or Azure or Gcp or Oidc`

          - `Aws object`

            Asserting party: the AWS account the organization is bound to.

            - `type: optional "aws"`

              default: aws

            - `account_id: string`

            - `signed_principal: string`

              The AWS-signed ARN of the IAM principal that requested the token.

          - `Azure object`

            Asserting party: the Azure subscription the organization is bound to.

            - `type: optional "azure"`

              default: azure

            - `subscription_id: string`

          - `Gcp object`

            Asserting party: the GCP project the organization is bound to.

            - `type: optional "gcp"`

              default: gcp

            - `project_number: string`

          - `Oidc object`

            Asserting party: a customer-registered OIDC federation issuer.

            - `type: optional "oidc"`

              default: oidc

            - `issuer: optional string or null`

              The federation issuer's URL. Null when the presented credential failed verification.

        - `ip_address: optional string or null`

        - `subject: optional string or null`

          The provider's verified identifier for the caller; its form depends on the provider.

        - `user_agent: optional string or null`

      - `AttestedDeviceActor object`

        An attested mobile device authenticated via Apple App Attest.

        - `type: optional "attested_device_actor"`

          default: attested_device_actor

        - `external_client_id: string`

        - `kid_hash: string`

        - `ip_address: optional string or null`

        - `user_agent: optional string or null`

    - `slack_team_id: string`

      Claim subject: a Slack team id for scope 'workspace', or an Enterprise Grid org id for scope 'enterprise_grid'. Use the scope field to tell which — never the value's prefix (legacy workspaces exist with E-prefixed team ids)

    - `id: optional string`

      Unique identifier for the activity e.g. 'activity_abcd1234'

    - `created_at: optional string`

      When this activity occurred.

      format: date-time

    - `organization_id: optional string or null`

      Organization ID this activity is associated with

    - `organization_uuid: optional string or null`

      Organization UUID where the activity occurred. Null when the activity is not tied to an organization (for example, login and logout events or calls to the Compliance API).

    - `scope: optional string or null`

      Blast radius of the revocation: 'workspace' for one Slack workspace, 'enterprise_grid' for every workspace in a Slack Enterprise Grid organization

  - `SlackWorkspaceClaimed object`

    A Slack workspace or Enterprise Grid organization was connected to the organization for Claude in Slack.

    - `type: optional "slack_workspace_claimed"`

      default: slack_workspace_claimed

    - `actor: APIActor or UserActor or UnauthenticatedUserActor or 9 more`

      - `APIActor object`

        - `type: optional "api_actor"`

          default: api_actor

        - `api_key_id: string`

        - `ip_address: string`

        - `user_agent: string`

      - `UserActor object`

        - `type: optional "user_actor"`

          default: user_actor

        - `email_address: string`

          format: email

        - `ip_address: string`

        - `user_agent: string`

        - `user_id: string`

      - `UnauthenticatedUserActor object`

        - `type: optional "unauthenticated_user_actor"`

          default: unauthenticated_user_actor

        - `ip_address: string`

        - `user_agent: string`

        - `unauthenticated_email_address: optional string or null`

          format: email

      - `AnthropicActor object`

        - `type: optional "anthropic_actor"`

          default: anthropic_actor

        - `email_address: optional string or null`

          format: email

      - `SystemActor object`

        Automated background processing performed by Anthropic systems, acting
        without a user or customer credential.

        - `type: optional "system_actor"`

          default: system_actor

        - `service: optional string or null`

          Name of the automated process that performed the action, when known.

      - `AgentActor object`

        An agent acting under its own identity rather than a user's.

        - `type: optional "agent_actor"`

          default: agent_actor

        - `agent_id: string`

          The agent's ID, such as "cagt_01HX...".

      - `AdminAPIKeyActor object`

        - `type: optional "admin_api_key_actor"`

          default: admin_api_key_actor

        - `admin_api_key_id: string`

        - `ip_address: string`

        - `user_agent: string`

      - `ServiceAccountActor object`

        - `type: optional "service_account_actor"`

          default: service_account_actor

        - `ip_address: string`

        - `service_account_id: string`

        - `user_agent: string`

      - `ScimDirectorySyncActor object`

        - `type: optional "scim_directory_sync_actor"`

          default: scim_directory_sync_actor

        - `directory_id: string`

        - `workos_event_id: string`

        - `idp_connection_type: optional string or null`

      - `FederatedIdentityActor object`

        A federated external workload authenticated via a verified OIDC token.

        Carries the verified issuer, subject, and audience claims from the
        presented JWT.

        - `type: optional "federated_identity_actor"`

          default: federated_identity_actor

        - `issuer: string`

        - `subject: string`

        - `audience: optional array of string`

        - `ip_address: optional string or null`

        - `user_agent: optional string or null`

      - `FederatedActor object`

        An external identity asserted by a trusted provider — a cloud-provider
        gateway or a customer-registered federation issuer — acting without an
        Anthropic-provisioned account or service account.

        - `type: optional "federated_actor"`

          default: federated_actor

        - `provider: Aws or Azure or Gcp or Oidc`

          - `Aws object`

            Asserting party: the AWS account the organization is bound to.

            - `type: optional "aws"`

              default: aws

            - `account_id: string`

            - `signed_principal: string`

              The AWS-signed ARN of the IAM principal that requested the token.

          - `Azure object`

            Asserting party: the Azure subscription the organization is bound to.

            - `type: optional "azure"`

              default: azure

            - `subscription_id: string`

          - `Gcp object`

            Asserting party: the GCP project the organization is bound to.

            - `type: optional "gcp"`

              default: gcp

            - `project_number: string`

          - `Oidc object`

            Asserting party: a customer-registered OIDC federation issuer.

            - `type: optional "oidc"`

              default: oidc

            - `issuer: optional string or null`

              The federation issuer's URL. Null when the presented credential failed verification.

        - `ip_address: optional string or null`

        - `subject: optional string or null`

          The provider's verified identifier for the caller; its form depends on the provider.

        - `user_agent: optional string or null`

      - `AttestedDeviceActor object`

        An attested mobile device authenticated via Apple App Attest.

        - `type: optional "attested_device_actor"`

          default: attested_device_actor

        - `external_client_id: string`

        - `kid_hash: string`

        - `ip_address: optional string or null`

        - `user_agent: optional string or null`

    - `slack_team_id: string`

      Claim subject: a Slack team id for scope 'workspace', or an Enterprise Grid org id for scope 'enterprise_grid'. Use the scope field to tell which — never the value's prefix (legacy workspaces exist with E-prefixed team ids)

    - `id: optional string`

      Unique identifier for the activity e.g. 'activity_abcd1234'

    - `created_at: optional string`

      When this activity occurred.

      format: date-time

    - `organization_id: optional string or null`

      Organization ID this activity is associated with

    - `organization_uuid: optional string or null`

      Organization UUID where the activity occurred. Null when the activity is not tied to an organization (for example, login and logout events or calls to the Compliance API).

    - `scope: optional string or null`

      Blast radius of the claim: 'workspace' for one Slack workspace, 'enterprise_grid' for every workspace in a Slack Enterprise Grid organization

  - `SocialLoginSucceeded object`

    A user successfully signed in with a social identity provider (Google, Apple, or Microsoft).

    - `type: optional "social_login_succeeded"`

      default: social_login_succeeded

    - `actor: APIActor or UserActor or UnauthenticatedUserActor or 9 more`

      - `APIActor object`

        - `type: optional "api_actor"`

          default: api_actor

        - `api_key_id: string`

        - `ip_address: string`

        - `user_agent: string`

      - `UserActor object`

        - `type: optional "user_actor"`

          default: user_actor

        - `email_address: string`

          format: email

        - `ip_address: string`

        - `user_agent: string`

        - `user_id: string`

      - `UnauthenticatedUserActor object`

        - `type: optional "unauthenticated_user_actor"`

          default: unauthenticated_user_actor

        - `ip_address: string`

        - `user_agent: string`

        - `unauthenticated_email_address: optional string or null`

          format: email

      - `AnthropicActor object`

        - `type: optional "anthropic_actor"`

          default: anthropic_actor

        - `email_address: optional string or null`

          format: email

      - `SystemActor object`

        Automated background processing performed by Anthropic systems, acting
        without a user or customer credential.

        - `type: optional "system_actor"`

          default: system_actor

        - `service: optional string or null`

          Name of the automated process that performed the action, when known.

      - `AgentActor object`

        An agent acting under its own identity rather than a user's.

        - `type: optional "agent_actor"`

          default: agent_actor

        - `agent_id: string`

          The agent's ID, such as "cagt_01HX...".

      - `AdminAPIKeyActor object`

        - `type: optional "admin_api_key_actor"`

          default: admin_api_key_actor

        - `admin_api_key_id: string`

        - `ip_address: string`

        - `user_agent: string`

      - `ServiceAccountActor object`

        - `type: optional "service_account_actor"`

          default: service_account_actor

        - `ip_address: string`

        - `service_account_id: string`

        - `user_agent: string`

      - `ScimDirectorySyncActor object`

        - `type: optional "scim_directory_sync_actor"`

          default: scim_directory_sync_actor

        - `directory_id: string`

        - `workos_event_id: string`

        - `idp_connection_type: optional string or null`

      - `FederatedIdentityActor object`

        A federated external workload authenticated via a verified OIDC token.

        Carries the verified issuer, subject, and audience claims from the
        presented JWT.

        - `type: optional "federated_identity_actor"`

          default: federated_identity_actor

        - `issuer: string`

        - `subject: string`

        - `audience: optional array of string`

        - `ip_address: optional string or null`

        - `user_agent: optional string or null`

      - `FederatedActor object`

        An external identity asserted by a trusted provider — a cloud-provider
        gateway or a customer-registered federation issuer — acting without an
        Anthropic-provisioned account or service account.

        - `type: optional "federated_actor"`

          default: federated_actor

        - `provider: Aws or Azure or Gcp or Oidc`

          - `Aws object`

            Asserting party: the AWS account the organization is bound to.

            - `type: optional "aws"`

              default: aws

            - `account_id: string`

            - `signed_principal: string`

              The AWS-signed ARN of the IAM principal that requested the token.

          - `Azure object`

            Asserting party: the Azure subscription the organization is bound to.

            - `type: optional "azure"`

              default: azure

            - `subscription_id: string`

          - `Gcp object`

            Asserting party: the GCP project the organization is bound to.

            - `type: optional "gcp"`

              default: gcp

            - `project_number: string`

          - `Oidc object`

            Asserting party: a customer-registered OIDC federation issuer.

            - `type: optional "oidc"`

              default: oidc

            - `issuer: optional string or null`

              The federation issuer's URL. Null when the presented credential failed verification.

        - `ip_address: optional string or null`

        - `subject: optional string or null`

          The provider's verified identifier for the caller; its form depends on the provider.

        - `user_agent: optional string or null`

      - `AttestedDeviceActor object`

        An attested mobile device authenticated via Apple App Attest.

        - `type: optional "attested_device_actor"`

          default: attested_device_actor

        - `external_client_id: string`

        - `kid_hash: string`

        - `ip_address: optional string or null`

        - `user_agent: optional string or null`

    - `provider: "apple" or "google" or "microsoft" or "unspecified"`

      The social identity provider the user signed in with: "google", "apple", or "microsoft".

      - `"apple"`

      - `"google"`

      - `"microsoft"`

      - `"unspecified"`

    - `id: optional string`

      Unique identifier for the activity e.g. 'activity_abcd1234'

    - `auth_method: optional "social" or "unspecified" or null`

      The method the user used to authenticate. May be absent on activities recorded before this field was introduced.

      - `"social"`

      - `"unspecified"`

    - `created_at: optional string`

      When this activity occurred.

      format: date-time

    - `mfa_method: optional "not_used" or "unspecified" or null`

      The second authentication factor performed during this login, if any. `null` when the second-factor status is not recorded on this event — for example, when authentication was delegated to an external identity provider and any second factor is not visible to Anthropic, or when this event is one step of a multistep login whose MFA is reported on another activity. May be absent on activities recorded before this field was introduced.

      - `"not_used"`

      - `"unspecified"`

    - `organization_id: optional string or null`

      Organization ID this activity is associated with

    - `organization_uuid: optional string or null`

      Organization UUID where the activity occurred. Null when the activity is not tied to an organization (for example, login and logout events or calls to the Compliance API).

  - `StepUpAuthenticationFailed object`

    An additional identity check failed.

    - `type: optional "step_up_authentication_failed"`

      default: step_up_authentication_failed

    - `actor: APIActor or UserActor or UnauthenticatedUserActor or 9 more`

      - `APIActor object`

        - `type: optional "api_actor"`

          default: api_actor

        - `api_key_id: string`

        - `ip_address: string`

        - `user_agent: string`

      - `UserActor object`

        - `type: optional "user_actor"`

          default: user_actor

        - `email_address: string`

          format: email

        - `ip_address: string`

        - `user_agent: string`

        - `user_id: string`

      - `UnauthenticatedUserActor object`

        - `type: optional "unauthenticated_user_actor"`

          default: unauthenticated_user_actor

        - `ip_address: string`

        - `user_agent: string`

        - `unauthenticated_email_address: optional string or null`

          format: email

      - `AnthropicActor object`

        - `type: optional "anthropic_actor"`

          default: anthropic_actor

        - `email_address: optional string or null`

          format: email

      - `SystemActor object`

        Automated background processing performed by Anthropic systems, acting
        without a user or customer credential.

        - `type: optional "system_actor"`

          default: system_actor

        - `service: optional string or null`

          Name of the automated process that performed the action, when known.

      - `AgentActor object`

        An agent acting under its own identity rather than a user's.

        - `type: optional "agent_actor"`

          default: agent_actor

        - `agent_id: string`

          The agent's ID, such as "cagt_01HX...".

      - `AdminAPIKeyActor object`

        - `type: optional "admin_api_key_actor"`

          default: admin_api_key_actor

        - `admin_api_key_id: string`

        - `ip_address: string`

        - `user_agent: string`

      - `ServiceAccountActor object`

        - `type: optional "service_account_actor"`

          default: service_account_actor

        - `ip_address: string`

        - `service_account_id: string`

        - `user_agent: string`

      - `ScimDirectorySyncActor object`

        - `type: optional "scim_directory_sync_actor"`

          default: scim_directory_sync_actor

        - `directory_id: string`

        - `workos_event_id: string`

        - `idp_connection_type: optional string or null`

      - `FederatedIdentityActor object`

        A federated external workload authenticated via a verified OIDC token.

        Carries the verified issuer, subject, and audience claims from the
        presented JWT.

        - `type: optional "federated_identity_actor"`

          default: federated_identity_actor

        - `issuer: string`

        - `subject: string`

        - `audience: optional array of string`

        - `ip_address: optional string or null`

        - `user_agent: optional string or null`

      - `FederatedActor object`

        An external identity asserted by a trusted provider — a cloud-provider
        gateway or a customer-registered federation issuer — acting without an
        Anthropic-provisioned account or service account.

        - `type: optional "federated_actor"`

          default: federated_actor

        - `provider: Aws or Azure or Gcp or Oidc`

          - `Aws object`

            Asserting party: the AWS account the organization is bound to.

            - `type: optional "aws"`

              default: aws

            - `account_id: string`

            - `signed_principal: string`

              The AWS-signed ARN of the IAM principal that requested the token.

          - `Azure object`

            Asserting party: the Azure subscription the organization is bound to.

            - `type: optional "azure"`

              default: azure

            - `subscription_id: string`

          - `Gcp object`

            Asserting party: the GCP project the organization is bound to.

            - `type: optional "gcp"`

              default: gcp

            - `project_number: string`

          - `Oidc object`

            Asserting party: a customer-registered OIDC federation issuer.

            - `type: optional "oidc"`

              default: oidc

            - `issuer: optional string or null`

              The federation issuer's URL. Null when the presented credential failed verification.

        - `ip_address: optional string or null`

        - `subject: optional string or null`

          The provider's verified identifier for the caller; its form depends on the provider.

        - `user_agent: optional string or null`

      - `AttestedDeviceActor object`

        An attested mobile device authenticated via Apple App Attest.

        - `type: optional "attested_device_actor"`

          default: attested_device_actor

        - `external_client_id: string`

        - `kid_hash: string`

        - `ip_address: optional string or null`

        - `user_agent: optional string or null`

    - `method: "device_key" or "unspecified" or "webauthn"`

      The verification method the user attempted.

      - `"device_key"`

      - `"unspecified"`

      - `"webauthn"`

    - `reason: "challenge_rejected" or "unspecified" or "verification_failed"`

      Why the attempt failed.

      - `"challenge_rejected"`

      - `"unspecified"`

      - `"verification_failed"`

    - `id: optional string`

      Unique identifier for the activity e.g. 'activity_abcd1234'

    - `created_at: optional string`

      When this activity occurred.

      format: date-time

    - `organization_id: optional string or null`

      Organization ID this activity is associated with

    - `organization_uuid: optional string or null`

      Organization UUID where the activity occurred. Null when the activity is not tied to an organization (for example, login and logout events or calls to the Compliance API).

    - `trusted_device_id: optional string or null`

      Identifier of the trusted device the attempt referenced, e.g. "tdev_...". Present only for the device key method.

  - `StepUpAuthenticationSucceeded object`

    The user completed an additional identity check to confirm a sensitive action.

    - `type: optional "step_up_authentication_succeeded"`

      default: step_up_authentication_succeeded

    - `actor: APIActor or UserActor or UnauthenticatedUserActor or 9 more`

      - `APIActor object`

        - `type: optional "api_actor"`

          default: api_actor

        - `api_key_id: string`

        - `ip_address: string`

        - `user_agent: string`

      - `UserActor object`

        - `type: optional "user_actor"`

          default: user_actor

        - `email_address: string`

          format: email

        - `ip_address: string`

        - `user_agent: string`

        - `user_id: string`

      - `UnauthenticatedUserActor object`

        - `type: optional "unauthenticated_user_actor"`

          default: unauthenticated_user_actor

        - `ip_address: string`

        - `user_agent: string`

        - `unauthenticated_email_address: optional string or null`

          format: email

      - `AnthropicActor object`

        - `type: optional "anthropic_actor"`

          default: anthropic_actor

        - `email_address: optional string or null`

          format: email

      - `SystemActor object`

        Automated background processing performed by Anthropic systems, acting
        without a user or customer credential.

        - `type: optional "system_actor"`

          default: system_actor

        - `service: optional string or null`

          Name of the automated process that performed the action, when known.

      - `AgentActor object`

        An agent acting under its own identity rather than a user's.

        - `type: optional "agent_actor"`

          default: agent_actor

        - `agent_id: string`

          The agent's ID, such as "cagt_01HX...".

      - `AdminAPIKeyActor object`

        - `type: optional "admin_api_key_actor"`

          default: admin_api_key_actor

        - `admin_api_key_id: string`

        - `ip_address: string`

        - `user_agent: string`

      - `ServiceAccountActor object`

        - `type: optional "service_account_actor"`

          default: service_account_actor

        - `ip_address: string`

        - `service_account_id: string`

        - `user_agent: string`

      - `ScimDirectorySyncActor object`

        - `type: optional "scim_directory_sync_actor"`

          default: scim_directory_sync_actor

        - `directory_id: string`

        - `workos_event_id: string`

        - `idp_connection_type: optional string or null`

      - `FederatedIdentityActor object`

        A federated external workload authenticated via a verified OIDC token.

        Carries the verified issuer, subject, and audience claims from the
        presented JWT.

        - `type: optional "federated_identity_actor"`

          default: federated_identity_actor

        - `issuer: string`

        - `subject: string`

        - `audience: optional array of string`

        - `ip_address: optional string or null`

        - `user_agent: optional string or null`

      - `FederatedActor object`

        An external identity asserted by a trusted provider — a cloud-provider
        gateway or a customer-registered federation issuer — acting without an
        Anthropic-provisioned account or service account.

        - `type: optional "federated_actor"`

          default: federated_actor

        - `provider: Aws or Azure or Gcp or Oidc`

          - `Aws object`

            Asserting party: the AWS account the organization is bound to.

            - `type: optional "aws"`

              default: aws

            - `account_id: string`

            - `signed_principal: string`

              The AWS-signed ARN of the IAM principal that requested the token.

          - `Azure object`

            Asserting party: the Azure subscription the organization is bound to.

            - `type: optional "azure"`

              default: azure

            - `subscription_id: string`

          - `Gcp object`

            Asserting party: the GCP project the organization is bound to.

            - `type: optional "gcp"`

              default: gcp

            - `project_number: string`

          - `Oidc object`

            Asserting party: a customer-registered OIDC federation issuer.

            - `type: optional "oidc"`

              default: oidc

            - `issuer: optional string or null`

              The federation issuer's URL. Null when the presented credential failed verification.

        - `ip_address: optional string or null`

        - `subject: optional string or null`

          The provider's verified identifier for the caller; its form depends on the provider.

        - `user_agent: optional string or null`

      - `AttestedDeviceActor object`

        An attested mobile device authenticated via Apple App Attest.

        - `type: optional "attested_device_actor"`

          default: attested_device_actor

        - `external_client_id: string`

        - `kid_hash: string`

        - `ip_address: optional string or null`

        - `user_agent: optional string or null`

    - `method: "device_key" or "unspecified" or "webauthn"`

      The verification method the user completed.

      - `"device_key"`

      - `"unspecified"`

      - `"webauthn"`

    - `id: optional string`

      Unique identifier for the activity e.g. 'activity_abcd1234'

    - `created_at: optional string`

      When this activity occurred.

      format: date-time

    - `organization_id: optional string or null`

      Organization ID this activity is associated with

    - `organization_uuid: optional string or null`

      Organization UUID where the activity occurred. Null when the activity is not tied to an organization (for example, login and logout events or calls to the Compliance API).

    - `trusted_device_id: optional string or null`

      Identifier of the trusted device used, e.g. "tdev_...". Present only for the device key method.

  - `StepUpCredentialEnrolled object`

    A user enrolled a passkey for confirming sensitive actions on their account.

    - `type: optional "step_up_credential_enrolled"`

      default: step_up_credential_enrolled

    - `actor: APIActor or UserActor or UnauthenticatedUserActor or 9 more`

      - `APIActor object`

        - `type: optional "api_actor"`

          default: api_actor

        - `api_key_id: string`

        - `ip_address: string`

        - `user_agent: string`

      - `UserActor object`

        - `type: optional "user_actor"`

          default: user_actor

        - `email_address: string`

          format: email

        - `ip_address: string`

        - `user_agent: string`

        - `user_id: string`

      - `UnauthenticatedUserActor object`

        - `type: optional "unauthenticated_user_actor"`

          default: unauthenticated_user_actor

        - `ip_address: string`

        - `user_agent: string`

        - `unauthenticated_email_address: optional string or null`

          format: email

      - `AnthropicActor object`

        - `type: optional "anthropic_actor"`

          default: anthropic_actor

        - `email_address: optional string or null`

          format: email

      - `SystemActor object`

        Automated background processing performed by Anthropic systems, acting
        without a user or customer credential.

        - `type: optional "system_actor"`

          default: system_actor

        - `service: optional string or null`

          Name of the automated process that performed the action, when known.

      - `AgentActor object`

        An agent acting under its own identity rather than a user's.

        - `type: optional "agent_actor"`

          default: agent_actor

        - `agent_id: string`

          The agent's ID, such as "cagt_01HX...".

      - `AdminAPIKeyActor object`

        - `type: optional "admin_api_key_actor"`

          default: admin_api_key_actor

        - `admin_api_key_id: string`

        - `ip_address: string`

        - `user_agent: string`

      - `ServiceAccountActor object`

        - `type: optional "service_account_actor"`

          default: service_account_actor

        - `ip_address: string`

        - `service_account_id: string`

        - `user_agent: string`

      - `ScimDirectorySyncActor object`

        - `type: optional "scim_directory_sync_actor"`

          default: scim_directory_sync_actor

        - `directory_id: string`

        - `workos_event_id: string`

        - `idp_connection_type: optional string or null`

      - `FederatedIdentityActor object`

        A federated external workload authenticated via a verified OIDC token.

        Carries the verified issuer, subject, and audience claims from the
        presented JWT.

        - `type: optional "federated_identity_actor"`

          default: federated_identity_actor

        - `issuer: string`

        - `subject: string`

        - `audience: optional array of string`

        - `ip_address: optional string or null`

        - `user_agent: optional string or null`

      - `FederatedActor object`

        An external identity asserted by a trusted provider — a cloud-provider
        gateway or a customer-registered federation issuer — acting without an
        Anthropic-provisioned account or service account.

        - `type: optional "federated_actor"`

          default: federated_actor

        - `provider: Aws or Azure or Gcp or Oidc`

          - `Aws object`

            Asserting party: the AWS account the organization is bound to.

            - `type: optional "aws"`

              default: aws

            - `account_id: string`

            - `signed_principal: string`

              The AWS-signed ARN of the IAM principal that requested the token.

          - `Azure object`

            Asserting party: the Azure subscription the organization is bound to.

            - `type: optional "azure"`

              default: azure

            - `subscription_id: string`

          - `Gcp object`

            Asserting party: the GCP project the organization is bound to.

            - `type: optional "gcp"`

              default: gcp

            - `project_number: string`

          - `Oidc object`

            Asserting party: a customer-registered OIDC federation issuer.

            - `type: optional "oidc"`

              default: oidc

            - `issuer: optional string or null`

              The federation issuer's URL. Null when the presented credential failed verification.

        - `ip_address: optional string or null`

        - `subject: optional string or null`

          The provider's verified identifier for the caller; its form depends on the provider.

        - `user_agent: optional string or null`

      - `AttestedDeviceActor object`

        An attested mobile device authenticated via Apple App Attest.

        - `type: optional "attested_device_actor"`

          default: attested_device_actor

        - `external_client_id: string`

        - `kid_hash: string`

        - `ip_address: optional string or null`

        - `user_agent: optional string or null`

    - `credential_id: string`

      Identifier of the enrolled credential, e.g. "sucr_...".

    - `id: optional string`

      Unique identifier for the activity e.g. 'activity_abcd1234'

    - `created_at: optional string`

      When this activity occurred.

      format: date-time

    - `organization_id: optional string or null`

      Organization ID this activity is associated with

    - `organization_uuid: optional string or null`

      Organization UUID where the activity occurred. Null when the activity is not tied to an organization (for example, login and logout events or calls to the Compliance API).

  - `StepUpCredentialRevoked object`

    A passkey for confirming sensitive actions was removed from a user's account.

    - `type: optional "step_up_credential_revoked"`

      default: step_up_credential_revoked

    - `actor: APIActor or UserActor or UnauthenticatedUserActor or 9 more`

      - `APIActor object`

        - `type: optional "api_actor"`

          default: api_actor

        - `api_key_id: string`

        - `ip_address: string`

        - `user_agent: string`

      - `UserActor object`

        - `type: optional "user_actor"`

          default: user_actor

        - `email_address: string`

          format: email

        - `ip_address: string`

        - `user_agent: string`

        - `user_id: string`

      - `UnauthenticatedUserActor object`

        - `type: optional "unauthenticated_user_actor"`

          default: unauthenticated_user_actor

        - `ip_address: string`

        - `user_agent: string`

        - `unauthenticated_email_address: optional string or null`

          format: email

      - `AnthropicActor object`

        - `type: optional "anthropic_actor"`

          default: anthropic_actor

        - `email_address: optional string or null`

          format: email

      - `SystemActor object`

        Automated background processing performed by Anthropic systems, acting
        without a user or customer credential.

        - `type: optional "system_actor"`

          default: system_actor

        - `service: optional string or null`

          Name of the automated process that performed the action, when known.

      - `AgentActor object`

        An agent acting under its own identity rather than a user's.

        - `type: optional "agent_actor"`

          default: agent_actor

        - `agent_id: string`

          The agent's ID, such as "cagt_01HX...".

      - `AdminAPIKeyActor object`

        - `type: optional "admin_api_key_actor"`

          default: admin_api_key_actor

        - `admin_api_key_id: string`

        - `ip_address: string`

        - `user_agent: string`

      - `ServiceAccountActor object`

        - `type: optional "service_account_actor"`

          default: service_account_actor

        - `ip_address: string`

        - `service_account_id: string`

        - `user_agent: string`

      - `ScimDirectorySyncActor object`

        - `type: optional "scim_directory_sync_actor"`

          default: scim_directory_sync_actor

        - `directory_id: string`

        - `workos_event_id: string`

        - `idp_connection_type: optional string or null`

      - `FederatedIdentityActor object`

        A federated external workload authenticated via a verified OIDC token.

        Carries the verified issuer, subject, and audience claims from the
        presented JWT.

        - `type: optional "federated_identity_actor"`

          default: federated_identity_actor

        - `issuer: string`

        - `subject: string`

        - `audience: optional array of string`

        - `ip_address: optional string or null`

        - `user_agent: optional string or null`

      - `FederatedActor object`

        An external identity asserted by a trusted provider — a cloud-provider
        gateway or a customer-registered federation issuer — acting without an
        Anthropic-provisioned account or service account.

        - `type: optional "federated_actor"`

          default: federated_actor

        - `provider: Aws or Azure or Gcp or Oidc`

          - `Aws object`

            Asserting party: the AWS account the organization is bound to.

            - `type: optional "aws"`

              default: aws

            - `account_id: string`

            - `signed_principal: string`

              The AWS-signed ARN of the IAM principal that requested the token.

          - `Azure object`

            Asserting party: the Azure subscription the organization is bound to.

            - `type: optional "azure"`

              default: azure

            - `subscription_id: string`

          - `Gcp object`

            Asserting party: the GCP project the organization is bound to.

            - `type: optional "gcp"`

              default: gcp

            - `project_number: string`

          - `Oidc object`

            Asserting party: a customer-registered OIDC federation issuer.

            - `type: optional "oidc"`

              default: oidc

            - `issuer: optional string or null`

              The federation issuer's URL. Null when the presented credential failed verification.

        - `ip_address: optional string or null`

        - `subject: optional string or null`

          The provider's verified identifier for the caller; its form depends on the provider.

        - `user_agent: optional string or null`

      - `AttestedDeviceActor object`

        An attested mobile device authenticated via Apple App Attest.

        - `type: optional "attested_device_actor"`

          default: attested_device_actor

        - `external_client_id: string`

        - `kid_hash: string`

        - `ip_address: optional string or null`

        - `user_agent: optional string or null`

    - `credential_id: string`

      Identifier of the removed credential, e.g. "sucr_...".

    - `id: optional string`

      Unique identifier for the activity e.g. 'activity_abcd1234'

    - `created_at: optional string`

      When this activity occurred.

      format: date-time

    - `organization_id: optional string or null`

      Organization ID this activity is associated with

    - `organization_uuid: optional string or null`

      Organization UUID where the activity occurred. Null when the activity is not tied to an organization (for example, login and logout events or calls to the Compliance API).

  - `SubscriptionCancellationScheduled object`

    Subscription cancellation was scheduled at end of billing period.

    - `type: optional "subscription_cancellation_scheduled"`

      default: subscription_cancellation_scheduled

    - `actor: APIActor or UserActor or UnauthenticatedUserActor or 9 more`

      - `APIActor object`

        - `type: optional "api_actor"`

          default: api_actor

        - `api_key_id: string`

        - `ip_address: string`

        - `user_agent: string`

      - `UserActor object`

        - `type: optional "user_actor"`

          default: user_actor

        - `email_address: string`

          format: email

        - `ip_address: string`

        - `user_agent: string`

        - `user_id: string`

      - `UnauthenticatedUserActor object`

        - `type: optional "unauthenticated_user_actor"`

          default: unauthenticated_user_actor

        - `ip_address: string`

        - `user_agent: string`

        - `unauthenticated_email_address: optional string or null`

          format: email

      - `AnthropicActor object`

        - `type: optional "anthropic_actor"`

          default: anthropic_actor

        - `email_address: optional string or null`

          format: email

      - `SystemActor object`

        Automated background processing performed by Anthropic systems, acting
        without a user or customer credential.

        - `type: optional "system_actor"`

          default: system_actor

        - `service: optional string or null`

          Name of the automated process that performed the action, when known.

      - `AgentActor object`

        An agent acting under its own identity rather than a user's.

        - `type: optional "agent_actor"`

          default: agent_actor

        - `agent_id: string`

          The agent's ID, such as "cagt_01HX...".

      - `AdminAPIKeyActor object`

        - `type: optional "admin_api_key_actor"`

          default: admin_api_key_actor

        - `admin_api_key_id: string`

        - `ip_address: string`

        - `user_agent: string`

      - `ServiceAccountActor object`

        - `type: optional "service_account_actor"`

          default: service_account_actor

        - `ip_address: string`

        - `service_account_id: string`

        - `user_agent: string`

      - `ScimDirectorySyncActor object`

        - `type: optional "scim_directory_sync_actor"`

          default: scim_directory_sync_actor

        - `directory_id: string`

        - `workos_event_id: string`

        - `idp_connection_type: optional string or null`

      - `FederatedIdentityActor object`

        A federated external workload authenticated via a verified OIDC token.

        Carries the verified issuer, subject, and audience claims from the
        presented JWT.

        - `type: optional "federated_identity_actor"`

          default: federated_identity_actor

        - `issuer: string`

        - `subject: string`

        - `audience: optional array of string`

        - `ip_address: optional string or null`

        - `user_agent: optional string or null`

      - `FederatedActor object`

        An external identity asserted by a trusted provider — a cloud-provider
        gateway or a customer-registered federation issuer — acting without an
        Anthropic-provisioned account or service account.

        - `type: optional "federated_actor"`

          default: federated_actor

        - `provider: Aws or Azure or Gcp or Oidc`

          - `Aws object`

            Asserting party: the AWS account the organization is bound to.

            - `type: optional "aws"`

              default: aws

            - `account_id: string`

            - `signed_principal: string`

              The AWS-signed ARN of the IAM principal that requested the token.

          - `Azure object`

            Asserting party: the Azure subscription the organization is bound to.

            - `type: optional "azure"`

              default: azure

            - `subscription_id: string`

          - `Gcp object`

            Asserting party: the GCP project the organization is bound to.

            - `type: optional "gcp"`

              default: gcp

            - `project_number: string`

          - `Oidc object`

            Asserting party: a customer-registered OIDC federation issuer.

            - `type: optional "oidc"`

              default: oidc

            - `issuer: optional string or null`

              The federation issuer's URL. Null when the presented credential failed verification.

        - `ip_address: optional string or null`

        - `subject: optional string or null`

          The provider's verified identifier for the caller; its form depends on the provider.

        - `user_agent: optional string or null`

      - `AttestedDeviceActor object`

        An attested mobile device authenticated via Apple App Attest.

        - `type: optional "attested_device_actor"`

          default: attested_device_actor

        - `external_client_id: string`

        - `kid_hash: string`

        - `ip_address: optional string or null`

        - `user_agent: optional string or null`

    - `id: optional string`

      Unique identifier for the activity e.g. 'activity_abcd1234'

    - `created_at: optional string`

      When this activity occurred.

      format: date-time

    - `organization_id: optional string or null`

      Organization ID this activity is associated with

    - `organization_uuid: optional string or null`

      Organization UUID where the activity occurred. Null when the activity is not tied to an organization (for example, login and logout events or calls to the Compliance API).

  - `SubscriptionQuantityUpdated object`

    Contracted subscription seat quantity was updated.

    - `type: optional "subscription_quantity_updated"`

      default: subscription_quantity_updated

    - `actor: APIActor or UserActor or UnauthenticatedUserActor or 9 more`

      - `APIActor object`

        - `type: optional "api_actor"`

          default: api_actor

        - `api_key_id: string`

        - `ip_address: string`

        - `user_agent: string`

      - `UserActor object`

        - `type: optional "user_actor"`

          default: user_actor

        - `email_address: string`

          format: email

        - `ip_address: string`

        - `user_agent: string`

        - `user_id: string`

      - `UnauthenticatedUserActor object`

        - `type: optional "unauthenticated_user_actor"`

          default: unauthenticated_user_actor

        - `ip_address: string`

        - `user_agent: string`

        - `unauthenticated_email_address: optional string or null`

          format: email

      - `AnthropicActor object`

        - `type: optional "anthropic_actor"`

          default: anthropic_actor

        - `email_address: optional string or null`

          format: email

      - `SystemActor object`

        Automated background processing performed by Anthropic systems, acting
        without a user or customer credential.

        - `type: optional "system_actor"`

          default: system_actor

        - `service: optional string or null`

          Name of the automated process that performed the action, when known.

      - `AgentActor object`

        An agent acting under its own identity rather than a user's.

        - `type: optional "agent_actor"`

          default: agent_actor

        - `agent_id: string`

          The agent's ID, such as "cagt_01HX...".

      - `AdminAPIKeyActor object`

        - `type: optional "admin_api_key_actor"`

          default: admin_api_key_actor

        - `admin_api_key_id: string`

        - `ip_address: string`

        - `user_agent: string`

      - `ServiceAccountActor object`

        - `type: optional "service_account_actor"`

          default: service_account_actor

        - `ip_address: string`

        - `service_account_id: string`

        - `user_agent: string`

      - `ScimDirectorySyncActor object`

        - `type: optional "scim_directory_sync_actor"`

          default: scim_directory_sync_actor

        - `directory_id: string`

        - `workos_event_id: string`

        - `idp_connection_type: optional string or null`

      - `FederatedIdentityActor object`

        A federated external workload authenticated via a verified OIDC token.

        Carries the verified issuer, subject, and audience claims from the
        presented JWT.

        - `type: optional "federated_identity_actor"`

          default: federated_identity_actor

        - `issuer: string`

        - `subject: string`

        - `audience: optional array of string`

        - `ip_address: optional string or null`

        - `user_agent: optional string or null`

      - `FederatedActor object`

        An external identity asserted by a trusted provider — a cloud-provider
        gateway or a customer-registered federation issuer — acting without an
        Anthropic-provisioned account or service account.

        - `type: optional "federated_actor"`

          default: federated_actor

        - `provider: Aws or Azure or Gcp or Oidc`

          - `Aws object`

            Asserting party: the AWS account the organization is bound to.

            - `type: optional "aws"`

              default: aws

            - `account_id: string`

            - `signed_principal: string`

              The AWS-signed ARN of the IAM principal that requested the token.

          - `Azure object`

            Asserting party: the Azure subscription the organization is bound to.

            - `type: optional "azure"`

              default: azure

            - `subscription_id: string`

          - `Gcp object`

            Asserting party: the GCP project the organization is bound to.

            - `type: optional "gcp"`

              default: gcp

            - `project_number: string`

          - `Oidc object`

            Asserting party: a customer-registered OIDC federation issuer.

            - `type: optional "oidc"`

              default: oidc

            - `issuer: optional string or null`

              The federation issuer's URL. Null when the presented credential failed verification.

        - `ip_address: optional string or null`

        - `subject: optional string or null`

          The provider's verified identifier for the caller; its form depends on the provider.

        - `user_agent: optional string or null`

      - `AttestedDeviceActor object`

        An attested mobile device authenticated via Apple App Attest.

        - `type: optional "attested_device_actor"`

          default: attested_device_actor

        - `external_client_id: string`

        - `kid_hash: string`

        - `ip_address: optional string or null`

        - `user_agent: optional string or null`

    - `added_seats: number`

      The number of seats added by this change.

    - `new_quantity: number`

      The contracted seat quantity after this change.

    - `id: optional string`

      Unique identifier for the activity e.g. 'activity_abcd1234'

    - `created_at: optional string`

      When this activity occurred.

      format: date-time

    - `organization_id: optional string or null`

      Organization ID this activity is associated with

    - `organization_uuid: optional string or null`

      Organization UUID where the activity occurred. Null when the activity is not tied to an organization (for example, login and logout events or calls to the Compliance API).

    - `previous_quantity: optional number or null`

      The contracted seat quantity before this change.

  - `SubscriptionRenewed object`

    A subscription was renewed.

    - `type: optional "subscription_renewed"`

      default: subscription_renewed

    - `actor: APIActor or UserActor or UnauthenticatedUserActor or 9 more`

      - `APIActor object`

        - `type: optional "api_actor"`

          default: api_actor

        - `api_key_id: string`

        - `ip_address: string`

        - `user_agent: string`

      - `UserActor object`

        - `type: optional "user_actor"`

          default: user_actor

        - `email_address: string`

          format: email

        - `ip_address: string`

        - `user_agent: string`

        - `user_id: string`

      - `UnauthenticatedUserActor object`

        - `type: optional "unauthenticated_user_actor"`

          default: unauthenticated_user_actor

        - `ip_address: string`

        - `user_agent: string`

        - `unauthenticated_email_address: optional string or null`

          format: email

      - `AnthropicActor object`

        - `type: optional "anthropic_actor"`

          default: anthropic_actor

        - `email_address: optional string or null`

          format: email

      - `SystemActor object`

        Automated background processing performed by Anthropic systems, acting
        without a user or customer credential.

        - `type: optional "system_actor"`

          default: system_actor

        - `service: optional string or null`

          Name of the automated process that performed the action, when known.

      - `AgentActor object`

        An agent acting under its own identity rather than a user's.

        - `type: optional "agent_actor"`

          default: agent_actor

        - `agent_id: string`

          The agent's ID, such as "cagt_01HX...".

      - `AdminAPIKeyActor object`

        - `type: optional "admin_api_key_actor"`

          default: admin_api_key_actor

        - `admin_api_key_id: string`

        - `ip_address: string`

        - `user_agent: string`

      - `ServiceAccountActor object`

        - `type: optional "service_account_actor"`

          default: service_account_actor

        - `ip_address: string`

        - `service_account_id: string`

        - `user_agent: string`

      - `ScimDirectorySyncActor object`

        - `type: optional "scim_directory_sync_actor"`

          default: scim_directory_sync_actor

        - `directory_id: string`

        - `workos_event_id: string`

        - `idp_connection_type: optional string or null`

      - `FederatedIdentityActor object`

        A federated external workload authenticated via a verified OIDC token.

        Carries the verified issuer, subject, and audience claims from the
        presented JWT.

        - `type: optional "federated_identity_actor"`

          default: federated_identity_actor

        - `issuer: string`

        - `subject: string`

        - `audience: optional array of string`

        - `ip_address: optional string or null`

        - `user_agent: optional string or null`

      - `FederatedActor object`

        An external identity asserted by a trusted provider — a cloud-provider
        gateway or a customer-registered federation issuer — acting without an
        Anthropic-provisioned account or service account.

        - `type: optional "federated_actor"`

          default: federated_actor

        - `provider: Aws or Azure or Gcp or Oidc`

          - `Aws object`

            Asserting party: the AWS account the organization is bound to.

            - `type: optional "aws"`

              default: aws

            - `account_id: string`

            - `signed_principal: string`

              The AWS-signed ARN of the IAM principal that requested the token.

          - `Azure object`

            Asserting party: the Azure subscription the organization is bound to.

            - `type: optional "azure"`

              default: azure

            - `subscription_id: string`

          - `Gcp object`

            Asserting party: the GCP project the organization is bound to.

            - `type: optional "gcp"`

              default: gcp

            - `project_number: string`

          - `Oidc object`

            Asserting party: a customer-registered OIDC federation issuer.

            - `type: optional "oidc"`

              default: oidc

            - `issuer: optional string or null`

              The federation issuer's URL. Null when the presented credential failed verification.

        - `ip_address: optional string or null`

        - `subject: optional string or null`

          The provider's verified identifier for the caller; its form depends on the provider.

        - `user_agent: optional string or null`

      - `AttestedDeviceActor object`

        An attested mobile device authenticated via Apple App Attest.

        - `type: optional "attested_device_actor"`

          default: attested_device_actor

        - `external_client_id: string`

        - `kid_hash: string`

        - `ip_address: optional string or null`

        - `user_agent: optional string or null`

    - `id: optional string`

      Unique identifier for the activity e.g. 'activity_abcd1234'

    - `billing_interval: optional string or null`

      Billing interval (e.g. monthly, annual).

    - `created_at: optional string`

      When this activity occurred.

      format: date-time

    - `organization_id: optional string or null`

      Organization ID this activity is associated with

    - `organization_uuid: optional string or null`

      Organization UUID where the activity occurred. Null when the activity is not tied to an organization (for example, login and logout events or calls to the Compliance API).

    - `plan_type: optional string or null`

      Plan type being renewed into (e.g. team).

  - `SubscriptionResumed object`

    A scheduled subscription cancellation was reversed.

    - `type: optional "subscription_resumed"`

      default: subscription_resumed

    - `actor: APIActor or UserActor or UnauthenticatedUserActor or 9 more`

      - `APIActor object`

        - `type: optional "api_actor"`

          default: api_actor

        - `api_key_id: string`

        - `ip_address: string`

        - `user_agent: string`

      - `UserActor object`

        - `type: optional "user_actor"`

          default: user_actor

        - `email_address: string`

          format: email

        - `ip_address: string`

        - `user_agent: string`

        - `user_id: string`

      - `UnauthenticatedUserActor object`

        - `type: optional "unauthenticated_user_actor"`

          default: unauthenticated_user_actor

        - `ip_address: string`

        - `user_agent: string`

        - `unauthenticated_email_address: optional string or null`

          format: email

      - `AnthropicActor object`

        - `type: optional "anthropic_actor"`

          default: anthropic_actor

        - `email_address: optional string or null`

          format: email

      - `SystemActor object`

        Automated background processing performed by Anthropic systems, acting
        without a user or customer credential.

        - `type: optional "system_actor"`

          default: system_actor

        - `service: optional string or null`

          Name of the automated process that performed the action, when known.

      - `AgentActor object`

        An agent acting under its own identity rather than a user's.

        - `type: optional "agent_actor"`

          default: agent_actor

        - `agent_id: string`

          The agent's ID, such as "cagt_01HX...".

      - `AdminAPIKeyActor object`

        - `type: optional "admin_api_key_actor"`

          default: admin_api_key_actor

        - `admin_api_key_id: string`

        - `ip_address: string`

        - `user_agent: string`

      - `ServiceAccountActor object`

        - `type: optional "service_account_actor"`

          default: service_account_actor

        - `ip_address: string`

        - `service_account_id: string`

        - `user_agent: string`

      - `ScimDirectorySyncActor object`

        - `type: optional "scim_directory_sync_actor"`

          default: scim_directory_sync_actor

        - `directory_id: string`

        - `workos_event_id: string`

        - `idp_connection_type: optional string or null`

      - `FederatedIdentityActor object`

        A federated external workload authenticated via a verified OIDC token.

        Carries the verified issuer, subject, and audience claims from the
        presented JWT.

        - `type: optional "federated_identity_actor"`

          default: federated_identity_actor

        - `issuer: string`

        - `subject: string`

        - `audience: optional array of string`

        - `ip_address: optional string or null`

        - `user_agent: optional string or null`

      - `FederatedActor object`

        An external identity asserted by a trusted provider — a cloud-provider
        gateway or a customer-registered federation issuer — acting without an
        Anthropic-provisioned account or service account.

        - `type: optional "federated_actor"`

          default: federated_actor

        - `provider: Aws or Azure or Gcp or Oidc`

          - `Aws object`

            Asserting party: the AWS account the organization is bound to.

            - `type: optional "aws"`

              default: aws

            - `account_id: string`

            - `signed_principal: string`

              The AWS-signed ARN of the IAM principal that requested the token.

          - `Azure object`

            Asserting party: the Azure subscription the organization is bound to.

            - `type: optional "azure"`

              default: azure

            - `subscription_id: string`

          - `Gcp object`

            Asserting party: the GCP project the organization is bound to.

            - `type: optional "gcp"`

              default: gcp

            - `project_number: string`

          - `Oidc object`

            Asserting party: a customer-registered OIDC federation issuer.

            - `type: optional "oidc"`

              default: oidc

            - `issuer: optional string or null`

              The federation issuer's URL. Null when the presented credential failed verification.

        - `ip_address: optional string or null`

        - `subject: optional string or null`

          The provider's verified identifier for the caller; its form depends on the provider.

        - `user_agent: optional string or null`

      - `AttestedDeviceActor object`

        An attested mobile device authenticated via Apple App Attest.

        - `type: optional "attested_device_actor"`

          default: attested_device_actor

        - `external_client_id: string`

        - `kid_hash: string`

        - `ip_address: optional string or null`

        - `user_agent: optional string or null`

    - `id: optional string`

      Unique identifier for the activity e.g. 'activity_abcd1234'

    - `created_at: optional string`

      When this activity occurred.

      format: date-time

    - `organization_id: optional string or null`

      Organization ID this activity is associated with

    - `organization_uuid: optional string or null`

      Organization UUID where the activity occurred. Null when the activity is not tied to an organization (for example, login and logout events or calls to the Compliance API).

  - `SubscriptionStarted object`

    A new subscription was created (Team or Enterprise).

    - `type: optional "subscription_started"`

      default: subscription_started

    - `actor: APIActor or UserActor or UnauthenticatedUserActor or 9 more`

      - `APIActor object`

        - `type: optional "api_actor"`

          default: api_actor

        - `api_key_id: string`

        - `ip_address: string`

        - `user_agent: string`

      - `UserActor object`

        - `type: optional "user_actor"`

          default: user_actor

        - `email_address: string`

          format: email

        - `ip_address: string`

        - `user_agent: string`

        - `user_id: string`

      - `UnauthenticatedUserActor object`

        - `type: optional "unauthenticated_user_actor"`

          default: unauthenticated_user_actor

        - `ip_address: string`

        - `user_agent: string`

        - `unauthenticated_email_address: optional string or null`

          format: email

      - `AnthropicActor object`

        - `type: optional "anthropic_actor"`

          default: anthropic_actor

        - `email_address: optional string or null`

          format: email

      - `SystemActor object`

        Automated background processing performed by Anthropic systems, acting
        without a user or customer credential.

        - `type: optional "system_actor"`

          default: system_actor

        - `service: optional string or null`

          Name of the automated process that performed the action, when known.

      - `AgentActor object`

        An agent acting under its own identity rather than a user's.

        - `type: optional "agent_actor"`

          default: agent_actor

        - `agent_id: string`

          The agent's ID, such as "cagt_01HX...".

      - `AdminAPIKeyActor object`

        - `type: optional "admin_api_key_actor"`

          default: admin_api_key_actor

        - `admin_api_key_id: string`

        - `ip_address: string`

        - `user_agent: string`

      - `ServiceAccountActor object`

        - `type: optional "service_account_actor"`

          default: service_account_actor

        - `ip_address: string`

        - `service_account_id: string`

        - `user_agent: string`

      - `ScimDirectorySyncActor object`

        - `type: optional "scim_directory_sync_actor"`

          default: scim_directory_sync_actor

        - `directory_id: string`

        - `workos_event_id: string`

        - `idp_connection_type: optional string or null`

      - `FederatedIdentityActor object`

        A federated external workload authenticated via a verified OIDC token.

        Carries the verified issuer, subject, and audience claims from the
        presented JWT.

        - `type: optional "federated_identity_actor"`

          default: federated_identity_actor

        - `issuer: string`

        - `subject: string`

        - `audience: optional array of string`

        - `ip_address: optional string or null`

        - `user_agent: optional string or null`

      - `FederatedActor object`

        An external identity asserted by a trusted provider — a cloud-provider
        gateway or a customer-registered federation issuer — acting without an
        Anthropic-provisioned account or service account.

        - `type: optional "federated_actor"`

          default: federated_actor

        - `provider: Aws or Azure or Gcp or Oidc`

          - `Aws object`

            Asserting party: the AWS account the organization is bound to.

            - `type: optional "aws"`

              default: aws

            - `account_id: string`

            - `signed_principal: string`

              The AWS-signed ARN of the IAM principal that requested the token.

          - `Azure object`

            Asserting party: the Azure subscription the organization is bound to.

            - `type: optional "azure"`

              default: azure

            - `subscription_id: string`

          - `Gcp object`

            Asserting party: the GCP project the organization is bound to.

            - `type: optional "gcp"`

              default: gcp

            - `project_number: string`

          - `Oidc object`

            Asserting party: a customer-registered OIDC federation issuer.

            - `type: optional "oidc"`

              default: oidc

            - `issuer: optional string or null`

              The federation issuer's URL. Null when the presented credential failed verification.

        - `ip_address: optional string or null`

        - `subject: optional string or null`

          The provider's verified identifier for the caller; its form depends on the provider.

        - `user_agent: optional string or null`

      - `AttestedDeviceActor object`

        An attested mobile device authenticated via Apple App Attest.

        - `type: optional "attested_device_actor"`

          default: attested_device_actor

        - `external_client_id: string`

        - `kid_hash: string`

        - `ip_address: optional string or null`

        - `user_agent: optional string or null`

    - `id: optional string`

      Unique identifier for the activity e.g. 'activity_abcd1234'

    - `billing_interval: optional string or null`

      Billing interval (e.g. monthly, annual).

    - `created_at: optional string`

      When this activity occurred.

      format: date-time

    - `organization_id: optional string or null`

      Organization ID this activity is associated with

    - `organization_uuid: optional string or null`

      Organization UUID where the activity occurred. Null when the activity is not tied to an organization (for example, login and logout events or calls to the Compliance API).

    - `plan_type: optional string or null`

      Type of subscription started (e.g. team, enterprise).

    - `seat_count: optional number or null`

      Number of seats purchased.

  - `SubscriptionUpgraded object`

    Subscription plan was upgraded (e.g. Team to Enterprise).

    - `type: optional "subscription_upgraded"`

      default: subscription_upgraded

    - `actor: APIActor or UserActor or UnauthenticatedUserActor or 9 more`

      - `APIActor object`

        - `type: optional "api_actor"`

          default: api_actor

        - `api_key_id: string`

        - `ip_address: string`

        - `user_agent: string`

      - `UserActor object`

        - `type: optional "user_actor"`

          default: user_actor

        - `email_address: string`

          format: email

        - `ip_address: string`

        - `user_agent: string`

        - `user_id: string`

      - `UnauthenticatedUserActor object`

        - `type: optional "unauthenticated_user_actor"`

          default: unauthenticated_user_actor

        - `ip_address: string`

        - `user_agent: string`

        - `unauthenticated_email_address: optional string or null`

          format: email

      - `AnthropicActor object`

        - `type: optional "anthropic_actor"`

          default: anthropic_actor

        - `email_address: optional string or null`

          format: email

      - `SystemActor object`

        Automated background processing performed by Anthropic systems, acting
        without a user or customer credential.

        - `type: optional "system_actor"`

          default: system_actor

        - `service: optional string or null`

          Name of the automated process that performed the action, when known.

      - `AgentActor object`

        An agent acting under its own identity rather than a user's.

        - `type: optional "agent_actor"`

          default: agent_actor

        - `agent_id: string`

          The agent's ID, such as "cagt_01HX...".

      - `AdminAPIKeyActor object`

        - `type: optional "admin_api_key_actor"`

          default: admin_api_key_actor

        - `admin_api_key_id: string`

        - `ip_address: string`

        - `user_agent: string`

      - `ServiceAccountActor object`

        - `type: optional "service_account_actor"`

          default: service_account_actor

        - `ip_address: string`

        - `service_account_id: string`

        - `user_agent: string`

      - `ScimDirectorySyncActor object`

        - `type: optional "scim_directory_sync_actor"`

          default: scim_directory_sync_actor

        - `directory_id: string`

        - `workos_event_id: string`

        - `idp_connection_type: optional string or null`

      - `FederatedIdentityActor object`

        A federated external workload authenticated via a verified OIDC token.

        Carries the verified issuer, subject, and audience claims from the
        presented JWT.

        - `type: optional "federated_identity_actor"`

          default: federated_identity_actor

        - `issuer: string`

        - `subject: string`

        - `audience: optional array of string`

        - `ip_address: optional string or null`

        - `user_agent: optional string or null`

      - `FederatedActor object`

        An external identity asserted by a trusted provider — a cloud-provider
        gateway or a customer-registered federation issuer — acting without an
        Anthropic-provisioned account or service account.

        - `type: optional "federated_actor"`

          default: federated_actor

        - `provider: Aws or Azure or Gcp or Oidc`

          - `Aws object`

            Asserting party: the AWS account the organization is bound to.

            - `type: optional "aws"`

              default: aws

            - `account_id: string`

            - `signed_principal: string`

              The AWS-signed ARN of the IAM principal that requested the token.

          - `Azure object`

            Asserting party: the Azure subscription the organization is bound to.

            - `type: optional "azure"`

              default: azure

            - `subscription_id: string`

          - `Gcp object`

            Asserting party: the GCP project the organization is bound to.

            - `type: optional "gcp"`

              default: gcp

            - `project_number: string`

          - `Oidc object`

            Asserting party: a customer-registered OIDC federation issuer.

            - `type: optional "oidc"`

              default: oidc

            - `issuer: optional string or null`

              The federation issuer's URL. Null when the presented credential failed verification.

        - `ip_address: optional string or null`

        - `subject: optional string or null`

          The provider's verified identifier for the caller; its form depends on the provider.

        - `user_agent: optional string or null`

      - `AttestedDeviceActor object`

        An attested mobile device authenticated via Apple App Attest.

        - `type: optional "attested_device_actor"`

          default: attested_device_actor

        - `external_client_id: string`

        - `kid_hash: string`

        - `ip_address: optional string or null`

        - `user_agent: optional string or null`

    - `id: optional string`

      Unique identifier for the activity e.g. 'activity_abcd1234'

    - `created_at: optional string`

      When this activity occurred.

      format: date-time

    - `new_plan: optional string or null`

      New plan type after upgrade.

    - `old_plan: optional string or null`

      Previous plan type.

    - `organization_id: optional string or null`

      Organization ID this activity is associated with

    - `organization_uuid: optional string or null`

      Organization UUID where the activity occurred. Null when the activity is not tied to an organization (for example, login and logout events or calls to the Compliance API).

  - `TrustedDeviceCredentialRotated object`

    The identity-verification credential of a trusted device was rotated to a new key.

    - `type: optional "trusted_device_credential_rotated"`

      default: trusted_device_credential_rotated

    - `actor: APIActor or UserActor or UnauthenticatedUserActor or 9 more`

      - `APIActor object`

        - `type: optional "api_actor"`

          default: api_actor

        - `api_key_id: string`

        - `ip_address: string`

        - `user_agent: string`

      - `UserActor object`

        - `type: optional "user_actor"`

          default: user_actor

        - `email_address: string`

          format: email

        - `ip_address: string`

        - `user_agent: string`

        - `user_id: string`

      - `UnauthenticatedUserActor object`

        - `type: optional "unauthenticated_user_actor"`

          default: unauthenticated_user_actor

        - `ip_address: string`

        - `user_agent: string`

        - `unauthenticated_email_address: optional string or null`

          format: email

      - `AnthropicActor object`

        - `type: optional "anthropic_actor"`

          default: anthropic_actor

        - `email_address: optional string or null`

          format: email

      - `SystemActor object`

        Automated background processing performed by Anthropic systems, acting
        without a user or customer credential.

        - `type: optional "system_actor"`

          default: system_actor

        - `service: optional string or null`

          Name of the automated process that performed the action, when known.

      - `AgentActor object`

        An agent acting under its own identity rather than a user's.

        - `type: optional "agent_actor"`

          default: agent_actor

        - `agent_id: string`

          The agent's ID, such as "cagt_01HX...".

      - `AdminAPIKeyActor object`

        - `type: optional "admin_api_key_actor"`

          default: admin_api_key_actor

        - `admin_api_key_id: string`

        - `ip_address: string`

        - `user_agent: string`

      - `ServiceAccountActor object`

        - `type: optional "service_account_actor"`

          default: service_account_actor

        - `ip_address: string`

        - `service_account_id: string`

        - `user_agent: string`

      - `ScimDirectorySyncActor object`

        - `type: optional "scim_directory_sync_actor"`

          default: scim_directory_sync_actor

        - `directory_id: string`

        - `workos_event_id: string`

        - `idp_connection_type: optional string or null`

      - `FederatedIdentityActor object`

        A federated external workload authenticated via a verified OIDC token.

        Carries the verified issuer, subject, and audience claims from the
        presented JWT.

        - `type: optional "federated_identity_actor"`

          default: federated_identity_actor

        - `issuer: string`

        - `subject: string`

        - `audience: optional array of string`

        - `ip_address: optional string or null`

        - `user_agent: optional string or null`

      - `FederatedActor object`

        An external identity asserted by a trusted provider — a cloud-provider
        gateway or a customer-registered federation issuer — acting without an
        Anthropic-provisioned account or service account.

        - `type: optional "federated_actor"`

          default: federated_actor

        - `provider: Aws or Azure or Gcp or Oidc`

          - `Aws object`

            Asserting party: the AWS account the organization is bound to.

            - `type: optional "aws"`

              default: aws

            - `account_id: string`

            - `signed_principal: string`

              The AWS-signed ARN of the IAM principal that requested the token.

          - `Azure object`

            Asserting party: the Azure subscription the organization is bound to.

            - `type: optional "azure"`

              default: azure

            - `subscription_id: string`

          - `Gcp object`

            Asserting party: the GCP project the organization is bound to.

            - `type: optional "gcp"`

              default: gcp

            - `project_number: string`

          - `Oidc object`

            Asserting party: a customer-registered OIDC federation issuer.

            - `type: optional "oidc"`

              default: oidc

            - `issuer: optional string or null`

              The federation issuer's URL. Null when the presented credential failed verification.

        - `ip_address: optional string or null`

        - `subject: optional string or null`

          The provider's verified identifier for the caller; its form depends on the provider.

        - `user_agent: optional string or null`

      - `AttestedDeviceActor object`

        An attested mobile device authenticated via Apple App Attest.

        - `type: optional "attested_device_actor"`

          default: attested_device_actor

        - `external_client_id: string`

        - `kid_hash: string`

        - `ip_address: optional string or null`

        - `user_agent: optional string or null`

    - `trusted_device_id: string`

      Identifier of the device whose credential was rotated, e.g. "tdev_...".

    - `id: optional string`

      Unique identifier for the activity e.g. 'activity_abcd1234'

    - `created_at: optional string`

      When this activity occurred.

      format: date-time

    - `organization_id: optional string or null`

      Organization ID this activity is associated with

    - `organization_uuid: optional string or null`

      Organization UUID where the activity occurred. Null when the activity is not tied to an organization (for example, login and logout events or calls to the Compliance API).

  - `TrustedDeviceEnrolled object`

    A device was enrolled as a trusted device for the user's account. Trusted devices can be used to confirm the user's identity for sensitive actions.

    - `type: optional "trusted_device_enrolled"`

      default: trusted_device_enrolled

    - `actor: APIActor or UserActor or UnauthenticatedUserActor or 9 more`

      - `APIActor object`

        - `type: optional "api_actor"`

          default: api_actor

        - `api_key_id: string`

        - `ip_address: string`

        - `user_agent: string`

      - `UserActor object`

        - `type: optional "user_actor"`

          default: user_actor

        - `email_address: string`

          format: email

        - `ip_address: string`

        - `user_agent: string`

        - `user_id: string`

      - `UnauthenticatedUserActor object`

        - `type: optional "unauthenticated_user_actor"`

          default: unauthenticated_user_actor

        - `ip_address: string`

        - `user_agent: string`

        - `unauthenticated_email_address: optional string or null`

          format: email

      - `AnthropicActor object`

        - `type: optional "anthropic_actor"`

          default: anthropic_actor

        - `email_address: optional string or null`

          format: email

      - `SystemActor object`

        Automated background processing performed by Anthropic systems, acting
        without a user or customer credential.

        - `type: optional "system_actor"`

          default: system_actor

        - `service: optional string or null`

          Name of the automated process that performed the action, when known.

      - `AgentActor object`

        An agent acting under its own identity rather than a user's.

        - `type: optional "agent_actor"`

          default: agent_actor

        - `agent_id: string`

          The agent's ID, such as "cagt_01HX...".

      - `AdminAPIKeyActor object`

        - `type: optional "admin_api_key_actor"`

          default: admin_api_key_actor

        - `admin_api_key_id: string`

        - `ip_address: string`

        - `user_agent: string`

      - `ServiceAccountActor object`

        - `type: optional "service_account_actor"`

          default: service_account_actor

        - `ip_address: string`

        - `service_account_id: string`

        - `user_agent: string`

      - `ScimDirectorySyncActor object`

        - `type: optional "scim_directory_sync_actor"`

          default: scim_directory_sync_actor

        - `directory_id: string`

        - `workos_event_id: string`

        - `idp_connection_type: optional string or null`

      - `FederatedIdentityActor object`

        A federated external workload authenticated via a verified OIDC token.

        Carries the verified issuer, subject, and audience claims from the
        presented JWT.

        - `type: optional "federated_identity_actor"`

          default: federated_identity_actor

        - `issuer: string`

        - `subject: string`

        - `audience: optional array of string`

        - `ip_address: optional string or null`

        - `user_agent: optional string or null`

      - `FederatedActor object`

        An external identity asserted by a trusted provider — a cloud-provider
        gateway or a customer-registered federation issuer — acting without an
        Anthropic-provisioned account or service account.

        - `type: optional "federated_actor"`

          default: federated_actor

        - `provider: Aws or Azure or Gcp or Oidc`

          - `Aws object`

            Asserting party: the AWS account the organization is bound to.

            - `type: optional "aws"`

              default: aws

            - `account_id: string`

            - `signed_principal: string`

              The AWS-signed ARN of the IAM principal that requested the token.

          - `Azure object`

            Asserting party: the Azure subscription the organization is bound to.

            - `type: optional "azure"`

              default: azure

            - `subscription_id: string`

          - `Gcp object`

            Asserting party: the GCP project the organization is bound to.

            - `type: optional "gcp"`

              default: gcp

            - `project_number: string`

          - `Oidc object`

            Asserting party: a customer-registered OIDC federation issuer.

            - `type: optional "oidc"`

              default: oidc

            - `issuer: optional string or null`

              The federation issuer's URL. Null when the presented credential failed verification.

        - `ip_address: optional string or null`

        - `subject: optional string or null`

          The provider's verified identifier for the caller; its form depends on the provider.

        - `user_agent: optional string or null`

      - `AttestedDeviceActor object`

        An attested mobile device authenticated via Apple App Attest.

        - `type: optional "attested_device_actor"`

          default: attested_device_actor

        - `external_client_id: string`

        - `kid_hash: string`

        - `ip_address: optional string or null`

        - `user_agent: optional string or null`

    - `enrollment_method: "oauth" or "session" or "unspecified"`

      How the user confirmed their identity when enrolling the device.

      - `"oauth"`

      - `"session"`

      - `"unspecified"`

    - `platform: "android" or "claude_in_slack" or "desktop_app" or 4 more`

      The kind of client the enrollment request came from.

      - `"android"`

      - `"claude_in_slack"`

      - `"desktop_app"`

      - `"ios"`

      - `"unspecified"`

      - `"web_claude_ai"`

      - `"web_console"`

    - `trusted_device_id: string`

      Identifier of the device that was enrolled, e.g. "tdev_...".

    - `id: optional string`

      Unique identifier for the activity e.g. 'activity_abcd1234'

    - `created_at: optional string`

      When this activity occurred.

      format: date-time

    - `organization_id: optional string or null`

      Organization ID this activity is associated with

    - `organization_uuid: optional string or null`

      Organization UUID where the activity occurred. Null when the activity is not tied to an organization (for example, login and logout events or calls to the Compliance API).

  - `TrustedDeviceRevoked object`

    A trusted device was removed from the user's account.

    - `type: optional "trusted_device_revoked"`

      default: trusted_device_revoked

    - `actor: APIActor or UserActor or UnauthenticatedUserActor or 9 more`

      - `APIActor object`

        - `type: optional "api_actor"`

          default: api_actor

        - `api_key_id: string`

        - `ip_address: string`

        - `user_agent: string`

      - `UserActor object`

        - `type: optional "user_actor"`

          default: user_actor

        - `email_address: string`

          format: email

        - `ip_address: string`

        - `user_agent: string`

        - `user_id: string`

      - `UnauthenticatedUserActor object`

        - `type: optional "unauthenticated_user_actor"`

          default: unauthenticated_user_actor

        - `ip_address: string`

        - `user_agent: string`

        - `unauthenticated_email_address: optional string or null`

          format: email

      - `AnthropicActor object`

        - `type: optional "anthropic_actor"`

          default: anthropic_actor

        - `email_address: optional string or null`

          format: email

      - `SystemActor object`

        Automated background processing performed by Anthropic systems, acting
        without a user or customer credential.

        - `type: optional "system_actor"`

          default: system_actor

        - `service: optional string or null`

          Name of the automated process that performed the action, when known.

      - `AgentActor object`

        An agent acting under its own identity rather than a user's.

        - `type: optional "agent_actor"`

          default: agent_actor

        - `agent_id: string`

          The agent's ID, such as "cagt_01HX...".

      - `AdminAPIKeyActor object`

        - `type: optional "admin_api_key_actor"`

          default: admin_api_key_actor

        - `admin_api_key_id: string`

        - `ip_address: string`

        - `user_agent: string`

      - `ServiceAccountActor object`

        - `type: optional "service_account_actor"`

          default: service_account_actor

        - `ip_address: string`

        - `service_account_id: string`

        - `user_agent: string`

      - `ScimDirectorySyncActor object`

        - `type: optional "scim_directory_sync_actor"`

          default: scim_directory_sync_actor

        - `directory_id: string`

        - `workos_event_id: string`

        - `idp_connection_type: optional string or null`

      - `FederatedIdentityActor object`

        A federated external workload authenticated via a verified OIDC token.

        Carries the verified issuer, subject, and audience claims from the
        presented JWT.

        - `type: optional "federated_identity_actor"`

          default: federated_identity_actor

        - `issuer: string`

        - `subject: string`

        - `audience: optional array of string`

        - `ip_address: optional string or null`

        - `user_agent: optional string or null`

      - `FederatedActor object`

        An external identity asserted by a trusted provider — a cloud-provider
        gateway or a customer-registered federation issuer — acting without an
        Anthropic-provisioned account or service account.

        - `type: optional "federated_actor"`

          default: federated_actor

        - `provider: Aws or Azure or Gcp or Oidc`

          - `Aws object`

            Asserting party: the AWS account the organization is bound to.

            - `type: optional "aws"`

              default: aws

            - `account_id: string`

            - `signed_principal: string`

              The AWS-signed ARN of the IAM principal that requested the token.

          - `Azure object`

            Asserting party: the Azure subscription the organization is bound to.

            - `type: optional "azure"`

              default: azure

            - `subscription_id: string`

          - `Gcp object`

            Asserting party: the GCP project the organization is bound to.

            - `type: optional "gcp"`

              default: gcp

            - `project_number: string`

          - `Oidc object`

            Asserting party: a customer-registered OIDC federation issuer.

            - `type: optional "oidc"`

              default: oidc

            - `issuer: optional string or null`

              The federation issuer's URL. Null when the presented credential failed verification.

        - `ip_address: optional string or null`

        - `subject: optional string or null`

          The provider's verified identifier for the caller; its form depends on the provider.

        - `user_agent: optional string or null`

      - `AttestedDeviceActor object`

        An attested mobile device authenticated via Apple App Attest.

        - `type: optional "attested_device_actor"`

          default: attested_device_actor

        - `external_client_id: string`

        - `kid_hash: string`

        - `ip_address: optional string or null`

        - `user_agent: optional string or null`

    - `reason: "org_member_removed" or "superseded" or "unspecified" or "user_revoked"`

      Why the device trust was removed.

      - `"org_member_removed"`

      - `"superseded"`

      - `"unspecified"`

      - `"user_revoked"`

    - `id: optional string`

      Unique identifier for the activity e.g. 'activity_abcd1234'

    - `created_at: optional string`

      When this activity occurred.

      format: date-time

    - `organization_id: optional string or null`

      Organization ID this activity is associated with

    - `organization_uuid: optional string or null`

      Organization UUID where the activity occurred. Null when the activity is not tied to an organization (for example, login and logout events or calls to the Compliance API).

    - `revoked_count: optional number or null`

      Number of devices removed. Set when a security action removed all of the user's trusted devices at once; absent when a single device was removed (see trusted_device_id).

    - `trusted_device_id: optional string or null`

      Identifier of the device that was removed, e.g. "tdev_...". Set when a single device was removed; absent when several devices were removed at once (see revoked_count).

  - `TunnelArchived object`

    An MCP tunnel was archived.

    - `type: optional "tunnel_archived"`

      default: tunnel_archived

    - `actor: APIActor or UserActor or UnauthenticatedUserActor or 9 more`

      - `APIActor object`

        - `type: optional "api_actor"`

          default: api_actor

        - `api_key_id: string`

        - `ip_address: string`

        - `user_agent: string`

      - `UserActor object`

        - `type: optional "user_actor"`

          default: user_actor

        - `email_address: string`

          format: email

        - `ip_address: string`

        - `user_agent: string`

        - `user_id: string`

      - `UnauthenticatedUserActor object`

        - `type: optional "unauthenticated_user_actor"`

          default: unauthenticated_user_actor

        - `ip_address: string`

        - `user_agent: string`

        - `unauthenticated_email_address: optional string or null`

          format: email

      - `AnthropicActor object`

        - `type: optional "anthropic_actor"`

          default: anthropic_actor

        - `email_address: optional string or null`

          format: email

      - `SystemActor object`

        Automated background processing performed by Anthropic systems, acting
        without a user or customer credential.

        - `type: optional "system_actor"`

          default: system_actor

        - `service: optional string or null`

          Name of the automated process that performed the action, when known.

      - `AgentActor object`

        An agent acting under its own identity rather than a user's.

        - `type: optional "agent_actor"`

          default: agent_actor

        - `agent_id: string`

          The agent's ID, such as "cagt_01HX...".

      - `AdminAPIKeyActor object`

        - `type: optional "admin_api_key_actor"`

          default: admin_api_key_actor

        - `admin_api_key_id: string`

        - `ip_address: string`

        - `user_agent: string`

      - `ServiceAccountActor object`

        - `type: optional "service_account_actor"`

          default: service_account_actor

        - `ip_address: string`

        - `service_account_id: string`

        - `user_agent: string`

      - `ScimDirectorySyncActor object`

        - `type: optional "scim_directory_sync_actor"`

          default: scim_directory_sync_actor

        - `directory_id: string`

        - `workos_event_id: string`

        - `idp_connection_type: optional string or null`

      - `FederatedIdentityActor object`

        A federated external workload authenticated via a verified OIDC token.

        Carries the verified issuer, subject, and audience claims from the
        presented JWT.

        - `type: optional "federated_identity_actor"`

          default: federated_identity_actor

        - `issuer: string`

        - `subject: string`

        - `audience: optional array of string`

        - `ip_address: optional string or null`

        - `user_agent: optional string or null`

      - `FederatedActor object`

        An external identity asserted by a trusted provider — a cloud-provider
        gateway or a customer-registered federation issuer — acting without an
        Anthropic-provisioned account or service account.

        - `type: optional "federated_actor"`

          default: federated_actor

        - `provider: Aws or Azure or Gcp or Oidc`

          - `Aws object`

            Asserting party: the AWS account the organization is bound to.

            - `type: optional "aws"`

              default: aws

            - `account_id: string`

            - `signed_principal: string`

              The AWS-signed ARN of the IAM principal that requested the token.

          - `Azure object`

            Asserting party: the Azure subscription the organization is bound to.

            - `type: optional "azure"`

              default: azure

            - `subscription_id: string`

          - `Gcp object`

            Asserting party: the GCP project the organization is bound to.

            - `type: optional "gcp"`

              default: gcp

            - `project_number: string`

          - `Oidc object`

            Asserting party: a customer-registered OIDC federation issuer.

            - `type: optional "oidc"`

              default: oidc

            - `issuer: optional string or null`

              The federation issuer's URL. Null when the presented credential failed verification.

        - `ip_address: optional string or null`

        - `subject: optional string or null`

          The provider's verified identifier for the caller; its form depends on the provider.

        - `user_agent: optional string or null`

      - `AttestedDeviceActor object`

        An attested mobile device authenticated via Apple App Attest.

        - `type: optional "attested_device_actor"`

          default: attested_device_actor

        - `external_client_id: string`

        - `kid_hash: string`

        - `ip_address: optional string or null`

        - `user_agent: optional string or null`

    - `tunnel_id: string`

    - `id: optional string`

      Unique identifier for the activity e.g. 'activity_abcd1234'

    - `created_at: optional string`

      When this activity occurred.

      format: date-time

    - `organization_id: optional string or null`

      Organization ID this activity is associated with

    - `organization_uuid: optional string or null`

      Organization UUID where the activity occurred. Null when the activity is not tied to an organization (for example, login and logout events or calls to the Compliance API).

  - `TunnelCertificateAdded object`

    An inner-TLS CA certificate was added to a tunnel.

    - `type: optional "tunnel_certificate_added"`

      default: tunnel_certificate_added

    - `actor: APIActor or UserActor or UnauthenticatedUserActor or 9 more`

      - `APIActor object`

        - `type: optional "api_actor"`

          default: api_actor

        - `api_key_id: string`

        - `ip_address: string`

        - `user_agent: string`

      - `UserActor object`

        - `type: optional "user_actor"`

          default: user_actor

        - `email_address: string`

          format: email

        - `ip_address: string`

        - `user_agent: string`

        - `user_id: string`

      - `UnauthenticatedUserActor object`

        - `type: optional "unauthenticated_user_actor"`

          default: unauthenticated_user_actor

        - `ip_address: string`

        - `user_agent: string`

        - `unauthenticated_email_address: optional string or null`

          format: email

      - `AnthropicActor object`

        - `type: optional "anthropic_actor"`

          default: anthropic_actor

        - `email_address: optional string or null`

          format: email

      - `SystemActor object`

        Automated background processing performed by Anthropic systems, acting
        without a user or customer credential.

        - `type: optional "system_actor"`

          default: system_actor

        - `service: optional string or null`

          Name of the automated process that performed the action, when known.

      - `AgentActor object`

        An agent acting under its own identity rather than a user's.

        - `type: optional "agent_actor"`

          default: agent_actor

        - `agent_id: string`

          The agent's ID, such as "cagt_01HX...".

      - `AdminAPIKeyActor object`

        - `type: optional "admin_api_key_actor"`

          default: admin_api_key_actor

        - `admin_api_key_id: string`

        - `ip_address: string`

        - `user_agent: string`

      - `ServiceAccountActor object`

        - `type: optional "service_account_actor"`

          default: service_account_actor

        - `ip_address: string`

        - `service_account_id: string`

        - `user_agent: string`

      - `ScimDirectorySyncActor object`

        - `type: optional "scim_directory_sync_actor"`

          default: scim_directory_sync_actor

        - `directory_id: string`

        - `workos_event_id: string`

        - `idp_connection_type: optional string or null`

      - `FederatedIdentityActor object`

        A federated external workload authenticated via a verified OIDC token.

        Carries the verified issuer, subject, and audience claims from the
        presented JWT.

        - `type: optional "federated_identity_actor"`

          default: federated_identity_actor

        - `issuer: string`

        - `subject: string`

        - `audience: optional array of string`

        - `ip_address: optional string or null`

        - `user_agent: optional string or null`

      - `FederatedActor object`

        An external identity asserted by a trusted provider — a cloud-provider
        gateway or a customer-registered federation issuer — acting without an
        Anthropic-provisioned account or service account.

        - `type: optional "federated_actor"`

          default: federated_actor

        - `provider: Aws or Azure or Gcp or Oidc`

          - `Aws object`

            Asserting party: the AWS account the organization is bound to.

            - `type: optional "aws"`

              default: aws

            - `account_id: string`

            - `signed_principal: string`

              The AWS-signed ARN of the IAM principal that requested the token.

          - `Azure object`

            Asserting party: the Azure subscription the organization is bound to.

            - `type: optional "azure"`

              default: azure

            - `subscription_id: string`

          - `Gcp object`

            Asserting party: the GCP project the organization is bound to.

            - `type: optional "gcp"`

              default: gcp

            - `project_number: string`

          - `Oidc object`

            Asserting party: a customer-registered OIDC federation issuer.

            - `type: optional "oidc"`

              default: oidc

            - `issuer: optional string or null`

              The federation issuer's URL. Null when the presented credential failed verification.

        - `ip_address: optional string or null`

        - `subject: optional string or null`

          The provider's verified identifier for the caller; its form depends on the provider.

        - `user_agent: optional string or null`

      - `AttestedDeviceActor object`

        An attested mobile device authenticated via Apple App Attest.

        - `type: optional "attested_device_actor"`

          default: attested_device_actor

        - `external_client_id: string`

        - `kid_hash: string`

        - `ip_address: optional string or null`

        - `user_agent: optional string or null`

    - `certificate_id: string`

    - `tunnel_id: string`

    - `id: optional string`

      Unique identifier for the activity e.g. 'activity_abcd1234'

    - `certificate_fingerprint: optional string or null`

    - `created_at: optional string`

      When this activity occurred.

      format: date-time

    - `organization_id: optional string or null`

      Organization ID this activity is associated with

    - `organization_uuid: optional string or null`

      Organization UUID where the activity occurred. Null when the activity is not tied to an organization (for example, login and logout events or calls to the Compliance API).

  - `TunnelCertificateRevoked object`

    An inner-TLS CA certificate was revoked from a tunnel.

    - `type: optional "tunnel_certificate_revoked"`

      default: tunnel_certificate_revoked

    - `actor: APIActor or UserActor or UnauthenticatedUserActor or 9 more`

      - `APIActor object`

        - `type: optional "api_actor"`

          default: api_actor

        - `api_key_id: string`

        - `ip_address: string`

        - `user_agent: string`

      - `UserActor object`

        - `type: optional "user_actor"`

          default: user_actor

        - `email_address: string`

          format: email

        - `ip_address: string`

        - `user_agent: string`

        - `user_id: string`

      - `UnauthenticatedUserActor object`

        - `type: optional "unauthenticated_user_actor"`

          default: unauthenticated_user_actor

        - `ip_address: string`

        - `user_agent: string`

        - `unauthenticated_email_address: optional string or null`

          format: email

      - `AnthropicActor object`

        - `type: optional "anthropic_actor"`

          default: anthropic_actor

        - `email_address: optional string or null`

          format: email

      - `SystemActor object`

        Automated background processing performed by Anthropic systems, acting
        without a user or customer credential.

        - `type: optional "system_actor"`

          default: system_actor

        - `service: optional string or null`

          Name of the automated process that performed the action, when known.

      - `AgentActor object`

        An agent acting under its own identity rather than a user's.

        - `type: optional "agent_actor"`

          default: agent_actor

        - `agent_id: string`

          The agent's ID, such as "cagt_01HX...".

      - `AdminAPIKeyActor object`

        - `type: optional "admin_api_key_actor"`

          default: admin_api_key_actor

        - `admin_api_key_id: string`

        - `ip_address: string`

        - `user_agent: string`

      - `ServiceAccountActor object`

        - `type: optional "service_account_actor"`

          default: service_account_actor

        - `ip_address: string`

        - `service_account_id: string`

        - `user_agent: string`

      - `ScimDirectorySyncActor object`

        - `type: optional "scim_directory_sync_actor"`

          default: scim_directory_sync_actor

        - `directory_id: string`

        - `workos_event_id: string`

        - `idp_connection_type: optional string or null`

      - `FederatedIdentityActor object`

        A federated external workload authenticated via a verified OIDC token.

        Carries the verified issuer, subject, and audience claims from the
        presented JWT.

        - `type: optional "federated_identity_actor"`

          default: federated_identity_actor

        - `issuer: string`

        - `subject: string`

        - `audience: optional array of string`

        - `ip_address: optional string or null`

        - `user_agent: optional string or null`

      - `FederatedActor object`

        An external identity asserted by a trusted provider — a cloud-provider
        gateway or a customer-registered federation issuer — acting without an
        Anthropic-provisioned account or service account.

        - `type: optional "federated_actor"`

          default: federated_actor

        - `provider: Aws or Azure or Gcp or Oidc`

          - `Aws object`

            Asserting party: the AWS account the organization is bound to.

            - `type: optional "aws"`

              default: aws

            - `account_id: string`

            - `signed_principal: string`

              The AWS-signed ARN of the IAM principal that requested the token.

          - `Azure object`

            Asserting party: the Azure subscription the organization is bound to.

            - `type: optional "azure"`

              default: azure

            - `subscription_id: string`

          - `Gcp object`

            Asserting party: the GCP project the organization is bound to.

            - `type: optional "gcp"`

              default: gcp

            - `project_number: string`

          - `Oidc object`

            Asserting party: a customer-registered OIDC federation issuer.

            - `type: optional "oidc"`

              default: oidc

            - `issuer: optional string or null`

              The federation issuer's URL. Null when the presented credential failed verification.

        - `ip_address: optional string or null`

        - `subject: optional string or null`

          The provider's verified identifier for the caller; its form depends on the provider.

        - `user_agent: optional string or null`

      - `AttestedDeviceActor object`

        An attested mobile device authenticated via Apple App Attest.

        - `type: optional "attested_device_actor"`

          default: attested_device_actor

        - `external_client_id: string`

        - `kid_hash: string`

        - `ip_address: optional string or null`

        - `user_agent: optional string or null`

    - `certificate_id: string`

    - `tunnel_id: string`

    - `id: optional string`

      Unique identifier for the activity e.g. 'activity_abcd1234'

    - `certificate_fingerprint: optional string or null`

    - `created_at: optional string`

      When this activity occurred.

      format: date-time

    - `organization_id: optional string or null`

      Organization ID this activity is associated with

    - `organization_uuid: optional string or null`

      Organization UUID where the activity occurred. Null when the activity is not tied to an organization (for example, login and logout events or calls to the Compliance API).

  - `TunnelCreated object`

    An MCP tunnel was created.

    - `type: optional "tunnel_created"`

      default: tunnel_created

    - `actor: APIActor or UserActor or UnauthenticatedUserActor or 9 more`

      - `APIActor object`

        - `type: optional "api_actor"`

          default: api_actor

        - `api_key_id: string`

        - `ip_address: string`

        - `user_agent: string`

      - `UserActor object`

        - `type: optional "user_actor"`

          default: user_actor

        - `email_address: string`

          format: email

        - `ip_address: string`

        - `user_agent: string`

        - `user_id: string`

      - `UnauthenticatedUserActor object`

        - `type: optional "unauthenticated_user_actor"`

          default: unauthenticated_user_actor

        - `ip_address: string`

        - `user_agent: string`

        - `unauthenticated_email_address: optional string or null`

          format: email

      - `AnthropicActor object`

        - `type: optional "anthropic_actor"`

          default: anthropic_actor

        - `email_address: optional string or null`

          format: email

      - `SystemActor object`

        Automated background processing performed by Anthropic systems, acting
        without a user or customer credential.

        - `type: optional "system_actor"`

          default: system_actor

        - `service: optional string or null`

          Name of the automated process that performed the action, when known.

      - `AgentActor object`

        An agent acting under its own identity rather than a user's.

        - `type: optional "agent_actor"`

          default: agent_actor

        - `agent_id: string`

          The agent's ID, such as "cagt_01HX...".

      - `AdminAPIKeyActor object`

        - `type: optional "admin_api_key_actor"`

          default: admin_api_key_actor

        - `admin_api_key_id: string`

        - `ip_address: string`

        - `user_agent: string`

      - `ServiceAccountActor object`

        - `type: optional "service_account_actor"`

          default: service_account_actor

        - `ip_address: string`

        - `service_account_id: string`

        - `user_agent: string`

      - `ScimDirectorySyncActor object`

        - `type: optional "scim_directory_sync_actor"`

          default: scim_directory_sync_actor

        - `directory_id: string`

        - `workos_event_id: string`

        - `idp_connection_type: optional string or null`

      - `FederatedIdentityActor object`

        A federated external workload authenticated via a verified OIDC token.

        Carries the verified issuer, subject, and audience claims from the
        presented JWT.

        - `type: optional "federated_identity_actor"`

          default: federated_identity_actor

        - `issuer: string`

        - `subject: string`

        - `audience: optional array of string`

        - `ip_address: optional string or null`

        - `user_agent: optional string or null`

      - `FederatedActor object`

        An external identity asserted by a trusted provider — a cloud-provider
        gateway or a customer-registered federation issuer — acting without an
        Anthropic-provisioned account or service account.

        - `type: optional "federated_actor"`

          default: federated_actor

        - `provider: Aws or Azure or Gcp or Oidc`

          - `Aws object`

            Asserting party: the AWS account the organization is bound to.

            - `type: optional "aws"`

              default: aws

            - `account_id: string`

            - `signed_principal: string`

              The AWS-signed ARN of the IAM principal that requested the token.

          - `Azure object`

            Asserting party: the Azure subscription the organization is bound to.

            - `type: optional "azure"`

              default: azure

            - `subscription_id: string`

          - `Gcp object`

            Asserting party: the GCP project the organization is bound to.

            - `type: optional "gcp"`

              default: gcp

            - `project_number: string`

          - `Oidc object`

            Asserting party: a customer-registered OIDC federation issuer.

            - `type: optional "oidc"`

              default: oidc

            - `issuer: optional string or null`

              The federation issuer's URL. Null when the presented credential failed verification.

        - `ip_address: optional string or null`

        - `subject: optional string or null`

          The provider's verified identifier for the caller; its form depends on the provider.

        - `user_agent: optional string or null`

      - `AttestedDeviceActor object`

        An attested mobile device authenticated via Apple App Attest.

        - `type: optional "attested_device_actor"`

          default: attested_device_actor

        - `external_client_id: string`

        - `kid_hash: string`

        - `ip_address: optional string or null`

        - `user_agent: optional string or null`

    - `tunnel_id: string`

    - `id: optional string`

      Unique identifier for the activity e.g. 'activity_abcd1234'

    - `created_at: optional string`

      When this activity occurred.

      format: date-time

    - `organization_id: optional string or null`

      Organization ID this activity is associated with

    - `organization_uuid: optional string or null`

      Organization UUID where the activity occurred. Null when the activity is not tied to an organization (for example, login and logout events or calls to the Compliance API).

    - `tunnel_token_id: optional string or null`

      Id of the tunnel token issued with the tunnel and returned once in the create response; set only when creating the tunnel also issued its token, and absent for a tunnel whose token is revealed separately

  - `TunnelTokenMinted object`

    An access token for MCP tunnels was created.

    - `type: optional "tunnel_token_minted"`

      default: tunnel_token_minted

    - `actor: APIActor or UserActor or UnauthenticatedUserActor or 9 more`

      - `APIActor object`

        - `type: optional "api_actor"`

          default: api_actor

        - `api_key_id: string`

        - `ip_address: string`

        - `user_agent: string`

      - `UserActor object`

        - `type: optional "user_actor"`

          default: user_actor

        - `email_address: string`

          format: email

        - `ip_address: string`

        - `user_agent: string`

        - `user_id: string`

      - `UnauthenticatedUserActor object`

        - `type: optional "unauthenticated_user_actor"`

          default: unauthenticated_user_actor

        - `ip_address: string`

        - `user_agent: string`

        - `unauthenticated_email_address: optional string or null`

          format: email

      - `AnthropicActor object`

        - `type: optional "anthropic_actor"`

          default: anthropic_actor

        - `email_address: optional string or null`

          format: email

      - `SystemActor object`

        Automated background processing performed by Anthropic systems, acting
        without a user or customer credential.

        - `type: optional "system_actor"`

          default: system_actor

        - `service: optional string or null`

          Name of the automated process that performed the action, when known.

      - `AgentActor object`

        An agent acting under its own identity rather than a user's.

        - `type: optional "agent_actor"`

          default: agent_actor

        - `agent_id: string`

          The agent's ID, such as "cagt_01HX...".

      - `AdminAPIKeyActor object`

        - `type: optional "admin_api_key_actor"`

          default: admin_api_key_actor

        - `admin_api_key_id: string`

        - `ip_address: string`

        - `user_agent: string`

      - `ServiceAccountActor object`

        - `type: optional "service_account_actor"`

          default: service_account_actor

        - `ip_address: string`

        - `service_account_id: string`

        - `user_agent: string`

      - `ScimDirectorySyncActor object`

        - `type: optional "scim_directory_sync_actor"`

          default: scim_directory_sync_actor

        - `directory_id: string`

        - `workos_event_id: string`

        - `idp_connection_type: optional string or null`

      - `FederatedIdentityActor object`

        A federated external workload authenticated via a verified OIDC token.

        Carries the verified issuer, subject, and audience claims from the
        presented JWT.

        - `type: optional "federated_identity_actor"`

          default: federated_identity_actor

        - `issuer: string`

        - `subject: string`

        - `audience: optional array of string`

        - `ip_address: optional string or null`

        - `user_agent: optional string or null`

      - `FederatedActor object`

        An external identity asserted by a trusted provider — a cloud-provider
        gateway or a customer-registered federation issuer — acting without an
        Anthropic-provisioned account or service account.

        - `type: optional "federated_actor"`

          default: federated_actor

        - `provider: Aws or Azure or Gcp or Oidc`

          - `Aws object`

            Asserting party: the AWS account the organization is bound to.

            - `type: optional "aws"`

              default: aws

            - `account_id: string`

            - `signed_principal: string`

              The AWS-signed ARN of the IAM principal that requested the token.

          - `Azure object`

            Asserting party: the Azure subscription the organization is bound to.

            - `type: optional "azure"`

              default: azure

            - `subscription_id: string`

          - `Gcp object`

            Asserting party: the GCP project the organization is bound to.

            - `type: optional "gcp"`

              default: gcp

            - `project_number: string`

          - `Oidc object`

            Asserting party: a customer-registered OIDC federation issuer.

            - `type: optional "oidc"`

              default: oidc

            - `issuer: optional string or null`

              The federation issuer's URL. Null when the presented credential failed verification.

        - `ip_address: optional string or null`

        - `subject: optional string or null`

          The provider's verified identifier for the caller; its form depends on the provider.

        - `user_agent: optional string or null`

      - `AttestedDeviceActor object`

        An attested mobile device authenticated via Apple App Attest.

        - `type: optional "attested_device_actor"`

          default: attested_device_actor

        - `external_client_id: string`

        - `kid_hash: string`

        - `ip_address: optional string or null`

        - `user_agent: optional string or null`

    - `token_id: string`

    - `id: optional string`

      Unique identifier for the activity e.g. 'activity_abcd1234'

    - `created_at: optional string`

      When this activity occurred.

      format: date-time

    - `organization_id: optional string or null`

      Organization ID this activity is associated with

    - `organization_uuid: optional string or null`

      Organization UUID where the activity occurred. Null when the activity is not tied to an organization (for example, login and logout events or calls to the Compliance API).

    - `token_name: optional string or null`

    - `tunnel_id: optional string or null`

      Id of the one tunnel that the token is limited to; absent for a token that is not limited to one tunnel

  - `TunnelTokenRevealed object`

    The Cloudflare connector secret for a tunnel was revealed to the caller.

    - `type: optional "tunnel_token_revealed"`

      default: tunnel_token_revealed

    - `actor: APIActor or UserActor or UnauthenticatedUserActor or 9 more`

      - `APIActor object`

        - `type: optional "api_actor"`

          default: api_actor

        - `api_key_id: string`

        - `ip_address: string`

        - `user_agent: string`

      - `UserActor object`

        - `type: optional "user_actor"`

          default: user_actor

        - `email_address: string`

          format: email

        - `ip_address: string`

        - `user_agent: string`

        - `user_id: string`

      - `UnauthenticatedUserActor object`

        - `type: optional "unauthenticated_user_actor"`

          default: unauthenticated_user_actor

        - `ip_address: string`

        - `user_agent: string`

        - `unauthenticated_email_address: optional string or null`

          format: email

      - `AnthropicActor object`

        - `type: optional "anthropic_actor"`

          default: anthropic_actor

        - `email_address: optional string or null`

          format: email

      - `SystemActor object`

        Automated background processing performed by Anthropic systems, acting
        without a user or customer credential.

        - `type: optional "system_actor"`

          default: system_actor

        - `service: optional string or null`

          Name of the automated process that performed the action, when known.

      - `AgentActor object`

        An agent acting under its own identity rather than a user's.

        - `type: optional "agent_actor"`

          default: agent_actor

        - `agent_id: string`

          The agent's ID, such as "cagt_01HX...".

      - `AdminAPIKeyActor object`

        - `type: optional "admin_api_key_actor"`

          default: admin_api_key_actor

        - `admin_api_key_id: string`

        - `ip_address: string`

        - `user_agent: string`

      - `ServiceAccountActor object`

        - `type: optional "service_account_actor"`

          default: service_account_actor

        - `ip_address: string`

        - `service_account_id: string`

        - `user_agent: string`

      - `ScimDirectorySyncActor object`

        - `type: optional "scim_directory_sync_actor"`

          default: scim_directory_sync_actor

        - `directory_id: string`

        - `workos_event_id: string`

        - `idp_connection_type: optional string or null`

      - `FederatedIdentityActor object`

        A federated external workload authenticated via a verified OIDC token.

        Carries the verified issuer, subject, and audience claims from the
        presented JWT.

        - `type: optional "federated_identity_actor"`

          default: federated_identity_actor

        - `issuer: string`

        - `subject: string`

        - `audience: optional array of string`

        - `ip_address: optional string or null`

        - `user_agent: optional string or null`

      - `FederatedActor object`

        An external identity asserted by a trusted provider — a cloud-provider
        gateway or a customer-registered federation issuer — acting without an
        Anthropic-provisioned account or service account.

        - `type: optional "federated_actor"`

          default: federated_actor

        - `provider: Aws or Azure or Gcp or Oidc`

          - `Aws object`

            Asserting party: the AWS account the organization is bound to.

            - `type: optional "aws"`

              default: aws

            - `account_id: string`

            - `signed_principal: string`

              The AWS-signed ARN of the IAM principal that requested the token.

          - `Azure object`

            Asserting party: the Azure subscription the organization is bound to.

            - `type: optional "azure"`

              default: azure

            - `subscription_id: string`

          - `Gcp object`

            Asserting party: the GCP project the organization is bound to.

            - `type: optional "gcp"`

              default: gcp

            - `project_number: string`

          - `Oidc object`

            Asserting party: a customer-registered OIDC federation issuer.

            - `type: optional "oidc"`

              default: oidc

            - `issuer: optional string or null`

              The federation issuer's URL. Null when the presented credential failed verification.

        - `ip_address: optional string or null`

        - `subject: optional string or null`

          The provider's verified identifier for the caller; its form depends on the provider.

        - `user_agent: optional string or null`

      - `AttestedDeviceActor object`

        An attested mobile device authenticated via Apple App Attest.

        - `type: optional "attested_device_actor"`

          default: attested_device_actor

        - `external_client_id: string`

        - `kid_hash: string`

        - `ip_address: optional string or null`

        - `user_agent: optional string or null`

    - `tunnel_id: string`

    - `tunnel_token_id: string`

    - `id: optional string`

      Unique identifier for the activity e.g. 'activity_abcd1234'

    - `created_at: optional string`

      When this activity occurred.

      format: date-time

    - `organization_id: optional string or null`

      Organization ID this activity is associated with

    - `organization_uuid: optional string or null`

      Organization UUID where the activity occurred. Null when the activity is not tied to an organization (for example, login and logout events or calls to the Compliance API).

  - `TunnelTokenRevoked object`

    An access token for MCP tunnels was revoked.

    - `type: optional "tunnel_token_revoked"`

      default: tunnel_token_revoked

    - `actor: APIActor or UserActor or UnauthenticatedUserActor or 9 more`

      - `APIActor object`

        - `type: optional "api_actor"`

          default: api_actor

        - `api_key_id: string`

        - `ip_address: string`

        - `user_agent: string`

      - `UserActor object`

        - `type: optional "user_actor"`

          default: user_actor

        - `email_address: string`

          format: email

        - `ip_address: string`

        - `user_agent: string`

        - `user_id: string`

      - `UnauthenticatedUserActor object`

        - `type: optional "unauthenticated_user_actor"`

          default: unauthenticated_user_actor

        - `ip_address: string`

        - `user_agent: string`

        - `unauthenticated_email_address: optional string or null`

          format: email

      - `AnthropicActor object`

        - `type: optional "anthropic_actor"`

          default: anthropic_actor

        - `email_address: optional string or null`

          format: email

      - `SystemActor object`

        Automated background processing performed by Anthropic systems, acting
        without a user or customer credential.

        - `type: optional "system_actor"`

          default: system_actor

        - `service: optional string or null`

          Name of the automated process that performed the action, when known.

      - `AgentActor object`

        An agent acting under its own identity rather than a user's.

        - `type: optional "agent_actor"`

          default: agent_actor

        - `agent_id: string`

          The agent's ID, such as "cagt_01HX...".

      - `AdminAPIKeyActor object`

        - `type: optional "admin_api_key_actor"`

          default: admin_api_key_actor

        - `admin_api_key_id: string`

        - `ip_address: string`

        - `user_agent: string`

      - `ServiceAccountActor object`

        - `type: optional "service_account_actor"`

          default: service_account_actor

        - `ip_address: string`

        - `service_account_id: string`

        - `user_agent: string`

      - `ScimDirectorySyncActor object`

        - `type: optional "scim_directory_sync_actor"`

          default: scim_directory_sync_actor

        - `directory_id: string`

        - `workos_event_id: string`

        - `idp_connection_type: optional string or null`

      - `FederatedIdentityActor object`

        A federated external workload authenticated via a verified OIDC token.

        Carries the verified issuer, subject, and audience claims from the
        presented JWT.

        - `type: optional "federated_identity_actor"`

          default: federated_identity_actor

        - `issuer: string`

        - `subject: string`

        - `audience: optional array of string`

        - `ip_address: optional string or null`

        - `user_agent: optional string or null`

      - `FederatedActor object`

        An external identity asserted by a trusted provider — a cloud-provider
        gateway or a customer-registered federation issuer — acting without an
        Anthropic-provisioned account or service account.

        - `type: optional "federated_actor"`

          default: federated_actor

        - `provider: Aws or Azure or Gcp or Oidc`

          - `Aws object`

            Asserting party: the AWS account the organization is bound to.

            - `type: optional "aws"`

              default: aws

            - `account_id: string`

            - `signed_principal: string`

              The AWS-signed ARN of the IAM principal that requested the token.

          - `Azure object`

            Asserting party: the Azure subscription the organization is bound to.

            - `type: optional "azure"`

              default: azure

            - `subscription_id: string`

          - `Gcp object`

            Asserting party: the GCP project the organization is bound to.

            - `type: optional "gcp"`

              default: gcp

            - `project_number: string`

          - `Oidc object`

            Asserting party: a customer-registered OIDC federation issuer.

            - `type: optional "oidc"`

              default: oidc

            - `issuer: optional string or null`

              The federation issuer's URL. Null when the presented credential failed verification.

        - `ip_address: optional string or null`

        - `subject: optional string or null`

          The provider's verified identifier for the caller; its form depends on the provider.

        - `user_agent: optional string or null`

      - `AttestedDeviceActor object`

        An attested mobile device authenticated via Apple App Attest.

        - `type: optional "attested_device_actor"`

          default: attested_device_actor

        - `external_client_id: string`

        - `kid_hash: string`

        - `ip_address: optional string or null`

        - `user_agent: optional string or null`

    - `token_id: string`

    - `id: optional string`

      Unique identifier for the activity e.g. 'activity_abcd1234'

    - `created_at: optional string`

      When this activity occurred.

      format: date-time

    - `organization_id: optional string or null`

      Organization ID this activity is associated with

    - `organization_uuid: optional string or null`

      Organization UUID where the activity occurred. Null when the activity is not tied to an organization (for example, login and logout events or calls to the Compliance API).

    - `token_name: optional string or null`

      Name the administrator gave the token when it was created, if any

  - `TunnelTokenRotated object`

    The Cloudflare connector secret for a tunnel was rotated.

    `tunnel_token_id` is the id of the *newly-issued* token. The previous
    token is invalidated by the rotation and its id is not recorded here.

    - `type: optional "tunnel_token_rotated"`

      default: tunnel_token_rotated

    - `actor: APIActor or UserActor or UnauthenticatedUserActor or 9 more`

      - `APIActor object`

        - `type: optional "api_actor"`

          default: api_actor

        - `api_key_id: string`

        - `ip_address: string`

        - `user_agent: string`

      - `UserActor object`

        - `type: optional "user_actor"`

          default: user_actor

        - `email_address: string`

          format: email

        - `ip_address: string`

        - `user_agent: string`

        - `user_id: string`

      - `UnauthenticatedUserActor object`

        - `type: optional "unauthenticated_user_actor"`

          default: unauthenticated_user_actor

        - `ip_address: string`

        - `user_agent: string`

        - `unauthenticated_email_address: optional string or null`

          format: email

      - `AnthropicActor object`

        - `type: optional "anthropic_actor"`

          default: anthropic_actor

        - `email_address: optional string or null`

          format: email

      - `SystemActor object`

        Automated background processing performed by Anthropic systems, acting
        without a user or customer credential.

        - `type: optional "system_actor"`

          default: system_actor

        - `service: optional string or null`

          Name of the automated process that performed the action, when known.

      - `AgentActor object`

        An agent acting under its own identity rather than a user's.

        - `type: optional "agent_actor"`

          default: agent_actor

        - `agent_id: string`

          The agent's ID, such as "cagt_01HX...".

      - `AdminAPIKeyActor object`

        - `type: optional "admin_api_key_actor"`

          default: admin_api_key_actor

        - `admin_api_key_id: string`

        - `ip_address: string`

        - `user_agent: string`

      - `ServiceAccountActor object`

        - `type: optional "service_account_actor"`

          default: service_account_actor

        - `ip_address: string`

        - `service_account_id: string`

        - `user_agent: string`

      - `ScimDirectorySyncActor object`

        - `type: optional "scim_directory_sync_actor"`

          default: scim_directory_sync_actor

        - `directory_id: string`

        - `workos_event_id: string`

        - `idp_connection_type: optional string or null`

      - `FederatedIdentityActor object`

        A federated external workload authenticated via a verified OIDC token.

        Carries the verified issuer, subject, and audience claims from the
        presented JWT.

        - `type: optional "federated_identity_actor"`

          default: federated_identity_actor

        - `issuer: string`

        - `subject: string`

        - `audience: optional array of string`

        - `ip_address: optional string or null`

        - `user_agent: optional string or null`

      - `FederatedActor object`

        An external identity asserted by a trusted provider — a cloud-provider
        gateway or a customer-registered federation issuer — acting without an
        Anthropic-provisioned account or service account.

        - `type: optional "federated_actor"`

          default: federated_actor

        - `provider: Aws or Azure or Gcp or Oidc`

          - `Aws object`

            Asserting party: the AWS account the organization is bound to.

            - `type: optional "aws"`

              default: aws

            - `account_id: string`

            - `signed_principal: string`

              The AWS-signed ARN of the IAM principal that requested the token.

          - `Azure object`

            Asserting party: the Azure subscription the organization is bound to.

            - `type: optional "azure"`

              default: azure

            - `subscription_id: string`

          - `Gcp object`

            Asserting party: the GCP project the organization is bound to.

            - `type: optional "gcp"`

              default: gcp

            - `project_number: string`

          - `Oidc object`

            Asserting party: a customer-registered OIDC federation issuer.

            - `type: optional "oidc"`

              default: oidc

            - `issuer: optional string or null`

              The federation issuer's URL. Null when the presented credential failed verification.

        - `ip_address: optional string or null`

        - `subject: optional string or null`

          The provider's verified identifier for the caller; its form depends on the provider.

        - `user_agent: optional string or null`

      - `AttestedDeviceActor object`

        An attested mobile device authenticated via Apple App Attest.

        - `type: optional "attested_device_actor"`

          default: attested_device_actor

        - `external_client_id: string`

        - `kid_hash: string`

        - `ip_address: optional string or null`

        - `user_agent: optional string or null`

    - `tunnel_id: string`

    - `tunnel_token_id: string`

    - `id: optional string`

      Unique identifier for the activity e.g. 'activity_abcd1234'

    - `created_at: optional string`

      When this activity occurred.

      format: date-time

    - `organization_id: optional string or null`

      Organization ID this activity is associated with

    - `organization_uuid: optional string or null`

      Organization UUID where the activity occurred. Null when the activity is not tied to an organization (for example, login and logout events or calls to the Compliance API).

    - `reason: optional string or null`

  - `TwoStepVerificationMethodAdded object`

    A two-step verification method was added to a user's account.

    - `type: optional "two_step_verification_method_added"`

      default: two_step_verification_method_added

    - `actor: APIActor or UserActor or UnauthenticatedUserActor or 9 more`

      - `APIActor object`

        - `type: optional "api_actor"`

          default: api_actor

        - `api_key_id: string`

        - `ip_address: string`

        - `user_agent: string`

      - `UserActor object`

        - `type: optional "user_actor"`

          default: user_actor

        - `email_address: string`

          format: email

        - `ip_address: string`

        - `user_agent: string`

        - `user_id: string`

      - `UnauthenticatedUserActor object`

        - `type: optional "unauthenticated_user_actor"`

          default: unauthenticated_user_actor

        - `ip_address: string`

        - `user_agent: string`

        - `unauthenticated_email_address: optional string or null`

          format: email

      - `AnthropicActor object`

        - `type: optional "anthropic_actor"`

          default: anthropic_actor

        - `email_address: optional string or null`

          format: email

      - `SystemActor object`

        Automated background processing performed by Anthropic systems, acting
        without a user or customer credential.

        - `type: optional "system_actor"`

          default: system_actor

        - `service: optional string or null`

          Name of the automated process that performed the action, when known.

      - `AgentActor object`

        An agent acting under its own identity rather than a user's.

        - `type: optional "agent_actor"`

          default: agent_actor

        - `agent_id: string`

          The agent's ID, such as "cagt_01HX...".

      - `AdminAPIKeyActor object`

        - `type: optional "admin_api_key_actor"`

          default: admin_api_key_actor

        - `admin_api_key_id: string`

        - `ip_address: string`

        - `user_agent: string`

      - `ServiceAccountActor object`

        - `type: optional "service_account_actor"`

          default: service_account_actor

        - `ip_address: string`

        - `service_account_id: string`

        - `user_agent: string`

      - `ScimDirectorySyncActor object`

        - `type: optional "scim_directory_sync_actor"`

          default: scim_directory_sync_actor

        - `directory_id: string`

        - `workos_event_id: string`

        - `idp_connection_type: optional string or null`

      - `FederatedIdentityActor object`

        A federated external workload authenticated via a verified OIDC token.

        Carries the verified issuer, subject, and audience claims from the
        presented JWT.

        - `type: optional "federated_identity_actor"`

          default: federated_identity_actor

        - `issuer: string`

        - `subject: string`

        - `audience: optional array of string`

        - `ip_address: optional string or null`

        - `user_agent: optional string or null`

      - `FederatedActor object`

        An external identity asserted by a trusted provider — a cloud-provider
        gateway or a customer-registered federation issuer — acting without an
        Anthropic-provisioned account or service account.

        - `type: optional "federated_actor"`

          default: federated_actor

        - `provider: Aws or Azure or Gcp or Oidc`

          - `Aws object`

            Asserting party: the AWS account the organization is bound to.

            - `type: optional "aws"`

              default: aws

            - `account_id: string`

            - `signed_principal: string`

              The AWS-signed ARN of the IAM principal that requested the token.

          - `Azure object`

            Asserting party: the Azure subscription the organization is bound to.

            - `type: optional "azure"`

              default: azure

            - `subscription_id: string`

          - `Gcp object`

            Asserting party: the GCP project the organization is bound to.

            - `type: optional "gcp"`

              default: gcp

            - `project_number: string`

          - `Oidc object`

            Asserting party: a customer-registered OIDC federation issuer.

            - `type: optional "oidc"`

              default: oidc

            - `issuer: optional string or null`

              The federation issuer's URL. Null when the presented credential failed verification.

        - `ip_address: optional string or null`

        - `subject: optional string or null`

          The provider's verified identifier for the caller; its form depends on the provider.

        - `user_agent: optional string or null`

      - `AttestedDeviceActor object`

        An attested mobile device authenticated via Apple App Attest.

        - `type: optional "attested_device_actor"`

          default: attested_device_actor

        - `external_client_id: string`

        - `kid_hash: string`

        - `ip_address: optional string or null`

        - `user_agent: optional string or null`

    - `method_id: string`

      Tagged ID of the two-step verification method that was added, e.g. "tsvm_...".

    - `method_type: "sms" or "unspecified"`

      The kind of two-step verification method that was added, where `sms` means codes sent by text message (values may be added over time).

      - `"sms"`

      - `"unspecified"`

    - `user_id: string`

      Tagged ID of the user whose two-step verification method was added, e.g. "user_01HX...".

    - `id: optional string`

      Unique identifier for the activity e.g. 'activity_abcd1234'

    - `created_at: optional string`

      When this activity occurred.

      format: date-time

    - `organization_id: optional string or null`

      Organization ID this activity is associated with

    - `organization_uuid: optional string or null`

      Organization UUID where the activity occurred. Null when the activity is not tied to an organization (for example, login and logout events or calls to the Compliance API).

  - `TwoStepVerificationMethodRemoved object`

    A two-step verification method was removed from a user's account.

    - `type: optional "two_step_verification_method_removed"`

      default: two_step_verification_method_removed

    - `actor: APIActor or UserActor or UnauthenticatedUserActor or 9 more`

      - `APIActor object`

        - `type: optional "api_actor"`

          default: api_actor

        - `api_key_id: string`

        - `ip_address: string`

        - `user_agent: string`

      - `UserActor object`

        - `type: optional "user_actor"`

          default: user_actor

        - `email_address: string`

          format: email

        - `ip_address: string`

        - `user_agent: string`

        - `user_id: string`

      - `UnauthenticatedUserActor object`

        - `type: optional "unauthenticated_user_actor"`

          default: unauthenticated_user_actor

        - `ip_address: string`

        - `user_agent: string`

        - `unauthenticated_email_address: optional string or null`

          format: email

      - `AnthropicActor object`

        - `type: optional "anthropic_actor"`

          default: anthropic_actor

        - `email_address: optional string or null`

          format: email

      - `SystemActor object`

        Automated background processing performed by Anthropic systems, acting
        without a user or customer credential.

        - `type: optional "system_actor"`

          default: system_actor

        - `service: optional string or null`

          Name of the automated process that performed the action, when known.

      - `AgentActor object`

        An agent acting under its own identity rather than a user's.

        - `type: optional "agent_actor"`

          default: agent_actor

        - `agent_id: string`

          The agent's ID, such as "cagt_01HX...".

      - `AdminAPIKeyActor object`

        - `type: optional "admin_api_key_actor"`

          default: admin_api_key_actor

        - `admin_api_key_id: string`

        - `ip_address: string`

        - `user_agent: string`

      - `ServiceAccountActor object`

        - `type: optional "service_account_actor"`

          default: service_account_actor

        - `ip_address: string`

        - `service_account_id: string`

        - `user_agent: string`

      - `ScimDirectorySyncActor object`

        - `type: optional "scim_directory_sync_actor"`

          default: scim_directory_sync_actor

        - `directory_id: string`

        - `workos_event_id: string`

        - `idp_connection_type: optional string or null`

      - `FederatedIdentityActor object`

        A federated external workload authenticated via a verified OIDC token.

        Carries the verified issuer, subject, and audience claims from the
        presented JWT.

        - `type: optional "federated_identity_actor"`

          default: federated_identity_actor

        - `issuer: string`

        - `subject: string`

        - `audience: optional array of string`

        - `ip_address: optional string or null`

        - `user_agent: optional string or null`

      - `FederatedActor object`

        An external identity asserted by a trusted provider — a cloud-provider
        gateway or a customer-registered federation issuer — acting without an
        Anthropic-provisioned account or service account.

        - `type: optional "federated_actor"`

          default: federated_actor

        - `provider: Aws or Azure or Gcp or Oidc`

          - `Aws object`

            Asserting party: the AWS account the organization is bound to.

            - `type: optional "aws"`

              default: aws

            - `account_id: string`

            - `signed_principal: string`

              The AWS-signed ARN of the IAM principal that requested the token.

          - `Azure object`

            Asserting party: the Azure subscription the organization is bound to.

            - `type: optional "azure"`

              default: azure

            - `subscription_id: string`

          - `Gcp object`

            Asserting party: the GCP project the organization is bound to.

            - `type: optional "gcp"`

              default: gcp

            - `project_number: string`

          - `Oidc object`

            Asserting party: a customer-registered OIDC federation issuer.

            - `type: optional "oidc"`

              default: oidc

            - `issuer: optional string or null`

              The federation issuer's URL. Null when the presented credential failed verification.

        - `ip_address: optional string or null`

        - `subject: optional string or null`

          The provider's verified identifier for the caller; its form depends on the provider.

        - `user_agent: optional string or null`

      - `AttestedDeviceActor object`

        An attested mobile device authenticated via Apple App Attest.

        - `type: optional "attested_device_actor"`

          default: attested_device_actor

        - `external_client_id: string`

        - `kid_hash: string`

        - `ip_address: optional string or null`

        - `user_agent: optional string or null`

    - `method_id: string`

      Tagged ID of the two-step verification method that was removed, e.g. "tsvm_...".

    - `method_type: "sms" or "unspecified"`

      The kind of two-step verification method that was removed, where `sms` means codes sent by text message (values may be added over time).

      - `"sms"`

      - `"unspecified"`

    - `user_id: string`

      Tagged ID of the user whose two-step verification method was removed, e.g. "user_01HX...".

    - `id: optional string`

      Unique identifier for the activity e.g. 'activity_abcd1234'

    - `created_at: optional string`

      When this activity occurred.

      format: date-time

    - `organization_id: optional string or null`

      Organization ID this activity is associated with

    - `organization_uuid: optional string or null`

      Organization UUID where the activity occurred. Null when the activity is not tied to an organization (for example, login and logout events or calls to the Compliance API).

  - `UserConsentRecorded object`

    User granted a consent for a specific entity (e.g. consumer health consent for an MCP server).

    - `type: optional "user_consent_recorded"`

      default: user_consent_recorded

    - `actor: APIActor or UserActor or UnauthenticatedUserActor or 9 more`

      - `APIActor object`

        - `type: optional "api_actor"`

          default: api_actor

        - `api_key_id: string`

        - `ip_address: string`

        - `user_agent: string`

      - `UserActor object`

        - `type: optional "user_actor"`

          default: user_actor

        - `email_address: string`

          format: email

        - `ip_address: string`

        - `user_agent: string`

        - `user_id: string`

      - `UnauthenticatedUserActor object`

        - `type: optional "unauthenticated_user_actor"`

          default: unauthenticated_user_actor

        - `ip_address: string`

        - `user_agent: string`

        - `unauthenticated_email_address: optional string or null`

          format: email

      - `AnthropicActor object`

        - `type: optional "anthropic_actor"`

          default: anthropic_actor

        - `email_address: optional string or null`

          format: email

      - `SystemActor object`

        Automated background processing performed by Anthropic systems, acting
        without a user or customer credential.

        - `type: optional "system_actor"`

          default: system_actor

        - `service: optional string or null`

          Name of the automated process that performed the action, when known.

      - `AgentActor object`

        An agent acting under its own identity rather than a user's.

        - `type: optional "agent_actor"`

          default: agent_actor

        - `agent_id: string`

          The agent's ID, such as "cagt_01HX...".

      - `AdminAPIKeyActor object`

        - `type: optional "admin_api_key_actor"`

          default: admin_api_key_actor

        - `admin_api_key_id: string`

        - `ip_address: string`

        - `user_agent: string`

      - `ServiceAccountActor object`

        - `type: optional "service_account_actor"`

          default: service_account_actor

        - `ip_address: string`

        - `service_account_id: string`

        - `user_agent: string`

      - `ScimDirectorySyncActor object`

        - `type: optional "scim_directory_sync_actor"`

          default: scim_directory_sync_actor

        - `directory_id: string`

        - `workos_event_id: string`

        - `idp_connection_type: optional string or null`

      - `FederatedIdentityActor object`

        A federated external workload authenticated via a verified OIDC token.

        Carries the verified issuer, subject, and audience claims from the
        presented JWT.

        - `type: optional "federated_identity_actor"`

          default: federated_identity_actor

        - `issuer: string`

        - `subject: string`

        - `audience: optional array of string`

        - `ip_address: optional string or null`

        - `user_agent: optional string or null`

      - `FederatedActor object`

        An external identity asserted by a trusted provider — a cloud-provider
        gateway or a customer-registered federation issuer — acting without an
        Anthropic-provisioned account or service account.

        - `type: optional "federated_actor"`

          default: federated_actor

        - `provider: Aws or Azure or Gcp or Oidc`

          - `Aws object`

            Asserting party: the AWS account the organization is bound to.

            - `type: optional "aws"`

              default: aws

            - `account_id: string`

            - `signed_principal: string`

              The AWS-signed ARN of the IAM principal that requested the token.

          - `Azure object`

            Asserting party: the Azure subscription the organization is bound to.

            - `type: optional "azure"`

              default: azure

            - `subscription_id: string`

          - `Gcp object`

            Asserting party: the GCP project the organization is bound to.

            - `type: optional "gcp"`

              default: gcp

            - `project_number: string`

          - `Oidc object`

            Asserting party: a customer-registered OIDC federation issuer.

            - `type: optional "oidc"`

              default: oidc

            - `issuer: optional string or null`

              The federation issuer's URL. Null when the presented credential failed verification.

        - `ip_address: optional string or null`

        - `subject: optional string or null`

          The provider's verified identifier for the caller; its form depends on the provider.

        - `user_agent: optional string or null`

      - `AttestedDeviceActor object`

        An attested mobile device authenticated via Apple App Attest.

        - `type: optional "attested_device_actor"`

          default: attested_device_actor

        - `external_client_id: string`

        - `kid_hash: string`

        - `ip_address: optional string or null`

        - `user_agent: optional string or null`

    - `consent_type: string`

      What was consented to, e.g. `commercial_terms` when the organization's primary owner accepted the Commercial Terms

    - `entity_id: string`

    - `entity_type: string`

    - `id: optional string`

      Unique identifier for the activity e.g. 'activity_abcd1234'

    - `created_at: optional string`

      When this activity occurred.

      format: date-time

    - `organization_id: optional string or null`

      Organization ID this activity is associated with

    - `organization_uuid: optional string or null`

      Organization UUID where the activity occurred. Null when the activity is not tied to an organization (for example, login and logout events or calls to the Compliance API).

  - `UserConsentRevoked object`

    User revoked a previously granted consent for a specific entity.

    - `type: optional "user_consent_revoked"`

      default: user_consent_revoked

    - `actor: APIActor or UserActor or UnauthenticatedUserActor or 9 more`

      - `APIActor object`

        - `type: optional "api_actor"`

          default: api_actor

        - `api_key_id: string`

        - `ip_address: string`

        - `user_agent: string`

      - `UserActor object`

        - `type: optional "user_actor"`

          default: user_actor

        - `email_address: string`

          format: email

        - `ip_address: string`

        - `user_agent: string`

        - `user_id: string`

      - `UnauthenticatedUserActor object`

        - `type: optional "unauthenticated_user_actor"`

          default: unauthenticated_user_actor

        - `ip_address: string`

        - `user_agent: string`

        - `unauthenticated_email_address: optional string or null`

          format: email

      - `AnthropicActor object`

        - `type: optional "anthropic_actor"`

          default: anthropic_actor

        - `email_address: optional string or null`

          format: email

      - `SystemActor object`

        Automated background processing performed by Anthropic systems, acting
        without a user or customer credential.

        - `type: optional "system_actor"`

          default: system_actor

        - `service: optional string or null`

          Name of the automated process that performed the action, when known.

      - `AgentActor object`

        An agent acting under its own identity rather than a user's.

        - `type: optional "agent_actor"`

          default: agent_actor

        - `agent_id: string`

          The agent's ID, such as "cagt_01HX...".

      - `AdminAPIKeyActor object`

        - `type: optional "admin_api_key_actor"`

          default: admin_api_key_actor

        - `admin_api_key_id: string`

        - `ip_address: string`

        - `user_agent: string`

      - `ServiceAccountActor object`

        - `type: optional "service_account_actor"`

          default: service_account_actor

        - `ip_address: string`

        - `service_account_id: string`

        - `user_agent: string`

      - `ScimDirectorySyncActor object`

        - `type: optional "scim_directory_sync_actor"`

          default: scim_directory_sync_actor

        - `directory_id: string`

        - `workos_event_id: string`

        - `idp_connection_type: optional string or null`

      - `FederatedIdentityActor object`

        A federated external workload authenticated via a verified OIDC token.

        Carries the verified issuer, subject, and audience claims from the
        presented JWT.

        - `type: optional "federated_identity_actor"`

          default: federated_identity_actor

        - `issuer: string`

        - `subject: string`

        - `audience: optional array of string`

        - `ip_address: optional string or null`

        - `user_agent: optional string or null`

      - `FederatedActor object`

        An external identity asserted by a trusted provider — a cloud-provider
        gateway or a customer-registered federation issuer — acting without an
        Anthropic-provisioned account or service account.

        - `type: optional "federated_actor"`

          default: federated_actor

        - `provider: Aws or Azure or Gcp or Oidc`

          - `Aws object`

            Asserting party: the AWS account the organization is bound to.

            - `type: optional "aws"`

              default: aws

            - `account_id: string`

            - `signed_principal: string`

              The AWS-signed ARN of the IAM principal that requested the token.

          - `Azure object`

            Asserting party: the Azure subscription the organization is bound to.

            - `type: optional "azure"`

              default: azure

            - `subscription_id: string`

          - `Gcp object`

            Asserting party: the GCP project the organization is bound to.

            - `type: optional "gcp"`

              default: gcp

            - `project_number: string`

          - `Oidc object`

            Asserting party: a customer-registered OIDC federation issuer.

            - `type: optional "oidc"`

              default: oidc

            - `issuer: optional string or null`

              The federation issuer's URL. Null when the presented credential failed verification.

        - `ip_address: optional string or null`

        - `subject: optional string or null`

          The provider's verified identifier for the caller; its form depends on the provider.

        - `user_agent: optional string or null`

      - `AttestedDeviceActor object`

        An attested mobile device authenticated via Apple App Attest.

        - `type: optional "attested_device_actor"`

          default: attested_device_actor

        - `external_client_id: string`

        - `kid_hash: string`

        - `ip_address: optional string or null`

        - `user_agent: optional string or null`

    - `id: optional string`

      Unique identifier for the activity e.g. 'activity_abcd1234'

    - `consent_id: optional string or null`

    - `consent_type: optional string or null`

    - `created_at: optional string`

      When this activity occurred.

      format: date-time

    - `entity_id: optional string or null`

    - `entity_type: optional string or null`

    - `organization_id: optional string or null`

      Organization ID this activity is associated with

    - `organization_uuid: optional string or null`

      Organization UUID where the activity occurred. Null when the activity is not tied to an organization (for example, login and logout events or calls to the Compliance API).

  - `ClaudeUserRoleUpdated object`

    A user's role within the organization was changed, or the user was added to or removed from the organization.

    - `type: optional "claude_user_role_updated"`

      default: claude_user_role_updated

    - `actor: APIActor or UserActor or UnauthenticatedUserActor or 9 more`

      - `APIActor object`

        - `type: optional "api_actor"`

          default: api_actor

        - `api_key_id: string`

        - `ip_address: string`

        - `user_agent: string`

      - `UserActor object`

        - `type: optional "user_actor"`

          default: user_actor

        - `email_address: string`

          format: email

        - `ip_address: string`

        - `user_agent: string`

        - `user_id: string`

      - `UnauthenticatedUserActor object`

        - `type: optional "unauthenticated_user_actor"`

          default: unauthenticated_user_actor

        - `ip_address: string`

        - `user_agent: string`

        - `unauthenticated_email_address: optional string or null`

          format: email

      - `AnthropicActor object`

        - `type: optional "anthropic_actor"`

          default: anthropic_actor

        - `email_address: optional string or null`

          format: email

      - `SystemActor object`

        Automated background processing performed by Anthropic systems, acting
        without a user or customer credential.

        - `type: optional "system_actor"`

          default: system_actor

        - `service: optional string or null`

          Name of the automated process that performed the action, when known.

      - `AgentActor object`

        An agent acting under its own identity rather than a user's.

        - `type: optional "agent_actor"`

          default: agent_actor

        - `agent_id: string`

          The agent's ID, such as "cagt_01HX...".

      - `AdminAPIKeyActor object`

        - `type: optional "admin_api_key_actor"`

          default: admin_api_key_actor

        - `admin_api_key_id: string`

        - `ip_address: string`

        - `user_agent: string`

      - `ServiceAccountActor object`

        - `type: optional "service_account_actor"`

          default: service_account_actor

        - `ip_address: string`

        - `service_account_id: string`

        - `user_agent: string`

      - `ScimDirectorySyncActor object`

        - `type: optional "scim_directory_sync_actor"`

          default: scim_directory_sync_actor

        - `directory_id: string`

        - `workos_event_id: string`

        - `idp_connection_type: optional string or null`

      - `FederatedIdentityActor object`

        A federated external workload authenticated via a verified OIDC token.

        Carries the verified issuer, subject, and audience claims from the
        presented JWT.

        - `type: optional "federated_identity_actor"`

          default: federated_identity_actor

        - `issuer: string`

        - `subject: string`

        - `audience: optional array of string`

        - `ip_address: optional string or null`

        - `user_agent: optional string or null`

      - `FederatedActor object`

        An external identity asserted by a trusted provider — a cloud-provider
        gateway or a customer-registered federation issuer — acting without an
        Anthropic-provisioned account or service account.

        - `type: optional "federated_actor"`

          default: federated_actor

        - `provider: Aws or Azure or Gcp or Oidc`

          - `Aws object`

            Asserting party: the AWS account the organization is bound to.

            - `type: optional "aws"`

              default: aws

            - `account_id: string`

            - `signed_principal: string`

              The AWS-signed ARN of the IAM principal that requested the token.

          - `Azure object`

            Asserting party: the Azure subscription the organization is bound to.

            - `type: optional "azure"`

              default: azure

            - `subscription_id: string`

          - `Gcp object`

            Asserting party: the GCP project the organization is bound to.

            - `type: optional "gcp"`

              default: gcp

            - `project_number: string`

          - `Oidc object`

            Asserting party: a customer-registered OIDC federation issuer.

            - `type: optional "oidc"`

              default: oidc

            - `issuer: optional string or null`

              The federation issuer's URL. Null when the presented credential failed verification.

        - `ip_address: optional string or null`

        - `subject: optional string or null`

          The provider's verified identifier for the caller; its form depends on the provider.

        - `user_agent: optional string or null`

      - `AttestedDeviceActor object`

        An attested mobile device authenticated via Apple App Attest.

        - `type: optional "attested_device_actor"`

          default: attested_device_actor

        - `external_client_id: string`

        - `kid_hash: string`

        - `ip_address: optional string or null`

        - `user_agent: optional string or null`

    - `user_email: string`

      Email of the user whose role was changed

    - `user_id: string`

      ID of the user whose role was changed

    - `id: optional string`

      Unique identifier for the activity e.g. 'activity_abcd1234'

    - `created_at: optional string`

      When this activity occurred.

      format: date-time

    - `current_role: optional string or null`

      If null, then user was removed from the Organization

    - `organization_id: optional string or null`

      Organization ID this activity is associated with

    - `organization_uuid: optional string or null`

      Organization UUID where the activity occurred. Null when the activity is not tied to an organization (for example, login and logout events or calls to the Compliance API).

    - `previous_role: optional string or null`

      If null, then user was added to the Organization

  - `ClaudeUserSettingsUpdated object`

    User updated their personal settings. Only changes to `account_advisor_memory_enabled`, `analysis_tool_enabled`, `artifacts_enabled`, `claude_code_pr_steward_enabled`, `claude_code_pr_steward_instructions`, `claude_code_workflows_enabled`, `cli_op_permissions_enabled`, `conversation_preferences`, `cowork_global_instructions`, `enabled_saffron` (memory, when saved for one organization), `google_calendar_integration_enabled`, `mcp_tools_enabled`, `past_chat_search_enabled` (when saved for one organization) and `web_search_enabled` are recorded; older events may also list other settings. The `previous_value` and `current_value` of `mcp_tools_enabled` can be null or absent, and are always null when `organization_id` is null.

    - `type: optional "claude_user_settings_updated"`

      default: claude_user_settings_updated

    - `actor: APIActor or UserActor or UnauthenticatedUserActor or 9 more`

      - `APIActor object`

        - `type: optional "api_actor"`

          default: api_actor

        - `api_key_id: string`

        - `ip_address: string`

        - `user_agent: string`

      - `UserActor object`

        - `type: optional "user_actor"`

          default: user_actor

        - `email_address: string`

          format: email

        - `ip_address: string`

        - `user_agent: string`

        - `user_id: string`

      - `UnauthenticatedUserActor object`

        - `type: optional "unauthenticated_user_actor"`

          default: unauthenticated_user_actor

        - `ip_address: string`

        - `user_agent: string`

        - `unauthenticated_email_address: optional string or null`

          format: email

      - `AnthropicActor object`

        - `type: optional "anthropic_actor"`

          default: anthropic_actor

        - `email_address: optional string or null`

          format: email

      - `SystemActor object`

        Automated background processing performed by Anthropic systems, acting
        without a user or customer credential.

        - `type: optional "system_actor"`

          default: system_actor

        - `service: optional string or null`

          Name of the automated process that performed the action, when known.

      - `AgentActor object`

        An agent acting under its own identity rather than a user's.

        - `type: optional "agent_actor"`

          default: agent_actor

        - `agent_id: string`

          The agent's ID, such as "cagt_01HX...".

      - `AdminAPIKeyActor object`

        - `type: optional "admin_api_key_actor"`

          default: admin_api_key_actor

        - `admin_api_key_id: string`

        - `ip_address: string`

        - `user_agent: string`

      - `ServiceAccountActor object`

        - `type: optional "service_account_actor"`

          default: service_account_actor

        - `ip_address: string`

        - `service_account_id: string`

        - `user_agent: string`

      - `ScimDirectorySyncActor object`

        - `type: optional "scim_directory_sync_actor"`

          default: scim_directory_sync_actor

        - `directory_id: string`

        - `workos_event_id: string`

        - `idp_connection_type: optional string or null`

      - `FederatedIdentityActor object`

        A federated external workload authenticated via a verified OIDC token.

        Carries the verified issuer, subject, and audience claims from the
        presented JWT.

        - `type: optional "federated_identity_actor"`

          default: federated_identity_actor

        - `issuer: string`

        - `subject: string`

        - `audience: optional array of string`

        - `ip_address: optional string or null`

        - `user_agent: optional string or null`

      - `FederatedActor object`

        An external identity asserted by a trusted provider — a cloud-provider
        gateway or a customer-registered federation issuer — acting without an
        Anthropic-provisioned account or service account.

        - `type: optional "federated_actor"`

          default: federated_actor

        - `provider: Aws or Azure or Gcp or Oidc`

          - `Aws object`

            Asserting party: the AWS account the organization is bound to.

            - `type: optional "aws"`

              default: aws

            - `account_id: string`

            - `signed_principal: string`

              The AWS-signed ARN of the IAM principal that requested the token.

          - `Azure object`

            Asserting party: the Azure subscription the organization is bound to.

            - `type: optional "azure"`

              default: azure

            - `subscription_id: string`

          - `Gcp object`

            Asserting party: the GCP project the organization is bound to.

            - `type: optional "gcp"`

              default: gcp

            - `project_number: string`

          - `Oidc object`

            Asserting party: a customer-registered OIDC federation issuer.

            - `type: optional "oidc"`

              default: oidc

            - `issuer: optional string or null`

              The federation issuer's URL. Null when the presented credential failed verification.

        - `ip_address: optional string or null`

        - `subject: optional string or null`

          The provider's verified identifier for the caller; its form depends on the provider.

        - `user_agent: optional string or null`

      - `AttestedDeviceActor object`

        An attested mobile device authenticated via Apple App Attest.

        - `type: optional "attested_device_actor"`

          default: attested_device_actor

        - `external_client_id: string`

        - `kid_hash: string`

        - `ip_address: optional string or null`

        - `user_agent: optional string or null`

    - `updates: array of FullName or DisplayName or ArtifactsEnabled or 24 more`

      - `FullName object`

        The full name setting was changed.

        - `type: optional "full_name"`

          default: full_name

        - `current_value: optional string or null`

          Setting value immediately after this change

        - `previous_value: optional string or null`

          Setting value immediately before this change

      - `DisplayName object`

        The display name setting was changed.

        - `type: optional "display_name"`

          default: display_name

        - `current_value: optional string or null`

          Setting value immediately after this change

        - `previous_value: optional string or null`

          Setting value immediately before this change

      - `ArtifactsEnabled object`

        The artifacts setting was changed.

        - `type: optional "artifacts_enabled"`

          default: artifacts_enabled

        - `current_value: optional boolean or null`

          Setting value immediately after this change

        - `previous_value: optional boolean or null`

          Setting value immediately before this change

      - `LatexEnabled object`

        The LaTeX setting was changed.

        - `type: optional "latex_enabled"`

          default: latex_enabled

        - `current_value: optional boolean or null`

          Setting value immediately after this change

        - `previous_value: optional boolean or null`

          Setting value immediately before this change

      - `AnalysisToolEnabled object`

        The analysis tool setting was changed.

        - `type: optional "analysis_tool_enabled"`

          default: analysis_tool_enabled

        - `current_value: optional boolean or null`

          Setting value immediately after this change

        - `previous_value: optional boolean or null`

          Setting value immediately before this change

      - `ChatSuggestionsEnabled object`

        The chat suggestions setting was changed.

        - `type: optional "chat_suggestions_enabled"`

          default: chat_suggestions_enabled

        - `current_value: optional boolean or null`

          Setting value immediately after this change

        - `previous_value: optional boolean or null`

          Setting value immediately before this change

      - `MultimodalPdfsEnabled object`

        The multimodal PDFs setting was changed.

        - `type: optional "multimodal_pdfs_enabled"`

          default: multimodal_pdfs_enabled

        - `current_value: optional boolean or null`

          Setting value immediately after this change

        - `previous_value: optional boolean or null`

          Setting value immediately before this change

      - `GdriveEnabled object`

        The Google Drive setting was changed.

        - `type: optional "gdrive_enabled"`

          default: gdrive_enabled

        - `current_value: optional boolean or null`

          Setting value immediately after this change

        - `previous_value: optional boolean or null`

          Setting value immediately before this change

      - `WebSearchEnabled object`

        The web search setting was changed.

        - `type: optional "web_search_enabled"`

          default: web_search_enabled

        - `current_value: optional boolean or null`

          Setting value immediately after this change

        - `previous_value: optional boolean or null`

          Setting value immediately before this change

      - `GeolocationEnabled object`

        The geolocation setting was changed.

        - `type: optional "geolocation_enabled"`

          default: geolocation_enabled

        - `current_value: optional boolean or null`

          Setting value immediately after this change

        - `previous_value: optional boolean or null`

          Setting value immediately before this change

      - `EnabledSaffron object`

        The user's own memory setting changed in the organization that the event names; a missing or null value means that the user's stored settings don't decide it, so the default applies, and the organization's settings can keep memory off regardless.

        - `type: optional "enabled_saffron"`

          default: enabled_saffron

        - `current_value: optional boolean or null`

          Setting value immediately after this change

        - `previous_value: optional boolean or null`

          Setting value immediately before this change

      - `AccountAdvisorMemoryEnabled object`

        The user changed their own setting that turns the account advisor's memory on or off, in the organization named in the event.

        - `type: optional "account_advisor_memory_enabled"`

          default: account_advisor_memory_enabled

        - `current_value: optional boolean or null`

          Setting value immediately after this change

        - `previous_value: optional boolean or null`

          Setting value immediately before this change

      - `McpToolsEnabled object`

        The MCP tools setting was changed.

        When the activity's `organization_id` is null, `previous_value` and
        `current_value` are always null: the change is recorded, but its values are
        not returned. When `organization_id` is set, they may list only the tools
        that changed, or be null or absent: this setting covers all of the user's
        organizations, so some changes are recorded without their values.

        - `type: optional "mcp_tools_enabled"`

          default: mcp_tools_enabled

        - `current_value: optional map[boolean] or null`

          Setting value immediately after this change

        - `previous_value: optional map[boolean] or null`

          Setting value immediately before this change

      - `CliOpPermissionsEnabled object`

        The CLI operation permissions setting was changed.

        - `type: optional "cli_op_permissions_enabled"`

          default: cli_op_permissions_enabled

        - `current_value: optional map[string] or null`

          Setting value immediately after this change

        - `previous_value: optional map[string] or null`

          Setting value immediately before this change

      - `GoogleDriveSearchEnabled object`

        The Google Drive search setting was changed.

        - `type: optional "google_drive_search_enabled"`

          default: google_drive_search_enabled

        - `current_value: optional boolean or null`

          Setting value immediately after this change

        - `previous_value: optional boolean or null`

          Setting value immediately before this change

      - `GmailIntegrationEnabled object`

        The Gmail integration setting was changed.

        - `type: optional "gmail_integration_enabled"`

          default: gmail_integration_enabled

        - `current_value: optional boolean or null`

          Setting value immediately after this change

        - `previous_value: optional boolean or null`

          Setting value immediately before this change

      - `GoogleCalendarIntegrationEnabled object`

        The Google Calendar integration setting was changed.

        - `type: optional "google_calendar_integration_enabled"`

          default: google_calendar_integration_enabled

        - `current_value: optional boolean or null`

          Setting value immediately after this change

        - `previous_value: optional boolean or null`

          Setting value immediately before this change

      - `ThinkingModeEnabled object`

        The thinking mode setting was changed.

        - `type: optional "thinking_mode_enabled"`

          default: thinking_mode_enabled

        - `current_value: optional "adaptive" or "extended" or "off" or "unspecified" or null`

          Setting value immediately after this change

          - `"adaptive"`

          - `"extended"`

          - `"off"`

          - `"unspecified"`

        - `previous_value: optional "adaptive" or "extended" or "off" or "unspecified" or null`

          Setting value immediately before this change

          - `"adaptive"`

          - `"extended"`

          - `"off"`

          - `"unspecified"`

      - `ResearchModeEnabled object`

        The research mode setting was changed.

        - `type: optional "research_mode_enabled"`

          default: research_mode_enabled

        - `current_value: optional boolean or null`

          Setting value immediately after this change

        - `previous_value: optional boolean or null`

          Setting value immediately before this change

      - `ComputerUseEnabled object`

        The computer use setting was changed.

        - `type: optional "computer_use_enabled"`

          default: computer_use_enabled

        - `current_value: optional boolean or null`

          Setting value immediately after this change

        - `previous_value: optional boolean or null`

          Setting value immediately before this change

      - `ClaudeAPIInArtifactsEnabled object`

        The Claude API in Artifacts setting was changed.

        - `type: optional "claude_api_in_artifacts_enabled"`

          default: claude_api_in_artifacts_enabled

        - `current_value: optional boolean or null`

          Setting value immediately after this change

        - `previous_value: optional boolean or null`

          Setting value immediately before this change

      - `ConversationPreferences object`

        The 'conversation_preferences' for the user were updated. Values omitted.

        - `type: optional "conversation_preferences"`

          default: conversation_preferences

      - `CoworkGlobalInstructions object`

        The Cowork global instructions were updated. Values omitted.

        - `type: optional "cowork_global_instructions"`

          default: cowork_global_instructions

      - `PastChatSearchEnabled object`

        The user's own past-chat search setting, which lets Claude search and reference their past chats, changed in the organization that the event names; a missing or null value means that the user has no on or off stored for that organization, so a default applies, and the feature can stay unavailable there regardless.

        - `type: optional "past_chat_search_enabled"`

          default: past_chat_search_enabled

        - `current_value: optional boolean or null`

          Setting value immediately after this change

        - `previous_value: optional boolean or null`

          Setting value immediately before this change

      - `ClaudeCodeWorkflowsEnabled object`

        The Claude Code Workflows setting for cloud sessions was changed for the user.

        - `type: optional "claude_code_workflows_enabled"`

          default: claude_code_workflows_enabled

        - `current_value: optional boolean or null`

          Setting value immediately after this change

        - `previous_value: optional boolean or null`

          Setting value immediately before this change

      - `ClaudeCodePrStewardEnabled object`

        The user's own PR Steward setting, which lets Claude look after their pull requests, was changed.

        - `type: optional "claude_code_pr_steward_enabled"`

          default: claude_code_pr_steward_enabled

        - `current_value: optional boolean or null`

          Setting value immediately after this change

        - `previous_value: optional boolean or null`

          Setting value immediately before this change; missing or null means that the user had saved no setting, so the organization's applied.

      - `ClaudeCodePrStewardInstructions object`

        The user's own instructions for PR Steward were updated. Values omitted.

        - `type: optional "claude_code_pr_steward_instructions"`

          default: claude_code_pr_steward_instructions

    - `id: optional string`

      Unique identifier for the activity e.g. 'activity_abcd1234'

    - `created_at: optional string`

      When this activity occurred.

      format: date-time

    - `organization_id: optional string or null`

      Organization ID this activity is associated with

    - `organization_uuid: optional string or null`

      Organization UUID where the activity occurred. Null when the activity is not tied to an organization (for example, login and logout events or calls to the Compliance API).

  - `VerificationEvidenceSubmitted object`

    Verification evidence was submitted for an organization's verification.

    - `type: optional "verification_evidence_submitted"`

      default: verification_evidence_submitted

    - `actor: APIActor or UserActor or UnauthenticatedUserActor or 9 more`

      - `APIActor object`

        - `type: optional "api_actor"`

          default: api_actor

        - `api_key_id: string`

        - `ip_address: string`

        - `user_agent: string`

      - `UserActor object`

        - `type: optional "user_actor"`

          default: user_actor

        - `email_address: string`

          format: email

        - `ip_address: string`

        - `user_agent: string`

        - `user_id: string`

      - `UnauthenticatedUserActor object`

        - `type: optional "unauthenticated_user_actor"`

          default: unauthenticated_user_actor

        - `ip_address: string`

        - `user_agent: string`

        - `unauthenticated_email_address: optional string or null`

          format: email

      - `AnthropicActor object`

        - `type: optional "anthropic_actor"`

          default: anthropic_actor

        - `email_address: optional string or null`

          format: email

      - `SystemActor object`

        Automated background processing performed by Anthropic systems, acting
        without a user or customer credential.

        - `type: optional "system_actor"`

          default: system_actor

        - `service: optional string or null`

          Name of the automated process that performed the action, when known.

      - `AgentActor object`

        An agent acting under its own identity rather than a user's.

        - `type: optional "agent_actor"`

          default: agent_actor

        - `agent_id: string`

          The agent's ID, such as "cagt_01HX...".

      - `AdminAPIKeyActor object`

        - `type: optional "admin_api_key_actor"`

          default: admin_api_key_actor

        - `admin_api_key_id: string`

        - `ip_address: string`

        - `user_agent: string`

      - `ServiceAccountActor object`

        - `type: optional "service_account_actor"`

          default: service_account_actor

        - `ip_address: string`

        - `service_account_id: string`

        - `user_agent: string`

      - `ScimDirectorySyncActor object`

        - `type: optional "scim_directory_sync_actor"`

          default: scim_directory_sync_actor

        - `directory_id: string`

        - `workos_event_id: string`

        - `idp_connection_type: optional string or null`

      - `FederatedIdentityActor object`

        A federated external workload authenticated via a verified OIDC token.

        Carries the verified issuer, subject, and audience claims from the
        presented JWT.

        - `type: optional "federated_identity_actor"`

          default: federated_identity_actor

        - `issuer: string`

        - `subject: string`

        - `audience: optional array of string`

        - `ip_address: optional string or null`

        - `user_agent: optional string or null`

      - `FederatedActor object`

        An external identity asserted by a trusted provider — a cloud-provider
        gateway or a customer-registered federation issuer — acting without an
        Anthropic-provisioned account or service account.

        - `type: optional "federated_actor"`

          default: federated_actor

        - `provider: Aws or Azure or Gcp or Oidc`

          - `Aws object`

            Asserting party: the AWS account the organization is bound to.

            - `type: optional "aws"`

              default: aws

            - `account_id: string`

            - `signed_principal: string`

              The AWS-signed ARN of the IAM principal that requested the token.

          - `Azure object`

            Asserting party: the Azure subscription the organization is bound to.

            - `type: optional "azure"`

              default: azure

            - `subscription_id: string`

          - `Gcp object`

            Asserting party: the GCP project the organization is bound to.

            - `type: optional "gcp"`

              default: gcp

            - `project_number: string`

          - `Oidc object`

            Asserting party: a customer-registered OIDC federation issuer.

            - `type: optional "oidc"`

              default: oidc

            - `issuer: optional string or null`

              The federation issuer's URL. Null when the presented credential failed verification.

        - `ip_address: optional string or null`

        - `subject: optional string or null`

          The provider's verified identifier for the caller; its form depends on the provider.

        - `user_agent: optional string or null`

      - `AttestedDeviceActor object`

        An attested mobile device authenticated via Apple App Attest.

        - `type: optional "attested_device_actor"`

          default: attested_device_actor

        - `external_client_id: string`

        - `kid_hash: string`

        - `ip_address: optional string or null`

        - `user_agent: optional string or null`

    - `verification_id: string`

      Tagged ID of the verification the evidence was submitted for.

    - `verification_type: string`

      The type of verification the evidence was submitted for.

    - `id: optional string`

      Unique identifier for the activity e.g. 'activity_abcd1234'

    - `created_at: optional string`

      When this activity occurred.

      format: date-time

    - `organization_id: optional string or null`

      Organization ID this activity is associated with

    - `organization_uuid: optional string or null`

      Organization UUID where the activity occurred. Null when the activity is not tied to an organization (for example, login and logout events or calls to the Compliance API).

  - `VerificationPortalAccountLinked object`

    An account was linked to the organization in the Verification Portal.

    - `type: optional "verification_portal_account_linked"`

      default: verification_portal_account_linked

    - `account_id: string`

      The account that was linked: an AWS account ID, a Google Cloud project number, or a user profile ID, e.g. "uprof_01HX...".

    - `account_type: "aws_account" or "google_cloud_project" or "unspecified" or "user_profile"`

      The kind of account that was linked (values may be added over time).

      - `"aws_account"`

      - `"google_cloud_project"`

      - `"unspecified"`

      - `"user_profile"`

    - `actor: APIActor or UserActor or UnauthenticatedUserActor or 9 more`

      - `APIActor object`

        - `type: optional "api_actor"`

          default: api_actor

        - `api_key_id: string`

        - `ip_address: string`

        - `user_agent: string`

      - `UserActor object`

        - `type: optional "user_actor"`

          default: user_actor

        - `email_address: string`

          format: email

        - `ip_address: string`

        - `user_agent: string`

        - `user_id: string`

      - `UnauthenticatedUserActor object`

        - `type: optional "unauthenticated_user_actor"`

          default: unauthenticated_user_actor

        - `ip_address: string`

        - `user_agent: string`

        - `unauthenticated_email_address: optional string or null`

          format: email

      - `AnthropicActor object`

        - `type: optional "anthropic_actor"`

          default: anthropic_actor

        - `email_address: optional string or null`

          format: email

      - `SystemActor object`

        Automated background processing performed by Anthropic systems, acting
        without a user or customer credential.

        - `type: optional "system_actor"`

          default: system_actor

        - `service: optional string or null`

          Name of the automated process that performed the action, when known.

      - `AgentActor object`

        An agent acting under its own identity rather than a user's.

        - `type: optional "agent_actor"`

          default: agent_actor

        - `agent_id: string`

          The agent's ID, such as "cagt_01HX...".

      - `AdminAPIKeyActor object`

        - `type: optional "admin_api_key_actor"`

          default: admin_api_key_actor

        - `admin_api_key_id: string`

        - `ip_address: string`

        - `user_agent: string`

      - `ServiceAccountActor object`

        - `type: optional "service_account_actor"`

          default: service_account_actor

        - `ip_address: string`

        - `service_account_id: string`

        - `user_agent: string`

      - `ScimDirectorySyncActor object`

        - `type: optional "scim_directory_sync_actor"`

          default: scim_directory_sync_actor

        - `directory_id: string`

        - `workos_event_id: string`

        - `idp_connection_type: optional string or null`

      - `FederatedIdentityActor object`

        A federated external workload authenticated via a verified OIDC token.

        Carries the verified issuer, subject, and audience claims from the
        presented JWT.

        - `type: optional "federated_identity_actor"`

          default: federated_identity_actor

        - `issuer: string`

        - `subject: string`

        - `audience: optional array of string`

        - `ip_address: optional string or null`

        - `user_agent: optional string or null`

      - `FederatedActor object`

        An external identity asserted by a trusted provider — a cloud-provider
        gateway or a customer-registered federation issuer — acting without an
        Anthropic-provisioned account or service account.

        - `type: optional "federated_actor"`

          default: federated_actor

        - `provider: Aws or Azure or Gcp or Oidc`

          - `Aws object`

            Asserting party: the AWS account the organization is bound to.

            - `type: optional "aws"`

              default: aws

            - `account_id: string`

            - `signed_principal: string`

              The AWS-signed ARN of the IAM principal that requested the token.

          - `Azure object`

            Asserting party: the Azure subscription the organization is bound to.

            - `type: optional "azure"`

              default: azure

            - `subscription_id: string`

          - `Gcp object`

            Asserting party: the GCP project the organization is bound to.

            - `type: optional "gcp"`

              default: gcp

            - `project_number: string`

          - `Oidc object`

            Asserting party: a customer-registered OIDC federation issuer.

            - `type: optional "oidc"`

              default: oidc

            - `issuer: optional string or null`

              The federation issuer's URL. Null when the presented credential failed verification.

        - `ip_address: optional string or null`

        - `subject: optional string or null`

          The provider's verified identifier for the caller; its form depends on the provider.

        - `user_agent: optional string or null`

      - `AttestedDeviceActor object`

        An attested mobile device authenticated via Apple App Attest.

        - `type: optional "attested_device_actor"`

          default: attested_device_actor

        - `external_client_id: string`

        - `kid_hash: string`

        - `ip_address: optional string or null`

        - `user_agent: optional string or null`

    - `id: optional string`

      Unique identifier for the activity e.g. 'activity_abcd1234'

    - `created_at: optional string`

      When this activity occurred.

      format: date-time

    - `organization_id: optional string or null`

      Organization ID this activity is associated with

    - `organization_uuid: optional string or null`

      Organization UUID where the activity occurred. Null when the activity is not tied to an organization (for example, login and logout events or calls to the Compliance API).

  - `VerificationPortalAccountUnlinked object`

    An account that had been linked in the Verification Portal was unlinked from the organization.

    - `type: optional "verification_portal_account_unlinked"`

      default: verification_portal_account_unlinked

    - `account_id: string`

      The account that was unlinked: an AWS account ID, a Google Cloud project number, or a user profile ID, e.g. "uprof_01HX...".

    - `account_type: "aws_account" or "google_cloud_project" or "unspecified" or "user_profile"`

      The kind of account that was unlinked (values may be added over time).

      - `"aws_account"`

      - `"google_cloud_project"`

      - `"unspecified"`

      - `"user_profile"`

    - `actor: APIActor or UserActor or UnauthenticatedUserActor or 9 more`

      - `APIActor object`

        - `type: optional "api_actor"`

          default: api_actor

        - `api_key_id: string`

        - `ip_address: string`

        - `user_agent: string`

      - `UserActor object`

        - `type: optional "user_actor"`

          default: user_actor

        - `email_address: string`

          format: email

        - `ip_address: string`

        - `user_agent: string`

        - `user_id: string`

      - `UnauthenticatedUserActor object`

        - `type: optional "unauthenticated_user_actor"`

          default: unauthenticated_user_actor

        - `ip_address: string`

        - `user_agent: string`

        - `unauthenticated_email_address: optional string or null`

          format: email

      - `AnthropicActor object`

        - `type: optional "anthropic_actor"`

          default: anthropic_actor

        - `email_address: optional string or null`

          format: email

      - `SystemActor object`

        Automated background processing performed by Anthropic systems, acting
        without a user or customer credential.

        - `type: optional "system_actor"`

          default: system_actor

        - `service: optional string or null`

          Name of the automated process that performed the action, when known.

      - `AgentActor object`

        An agent acting under its own identity rather than a user's.

        - `type: optional "agent_actor"`

          default: agent_actor

        - `agent_id: string`

          The agent's ID, such as "cagt_01HX...".

      - `AdminAPIKeyActor object`

        - `type: optional "admin_api_key_actor"`

          default: admin_api_key_actor

        - `admin_api_key_id: string`

        - `ip_address: string`

        - `user_agent: string`

      - `ServiceAccountActor object`

        - `type: optional "service_account_actor"`

          default: service_account_actor

        - `ip_address: string`

        - `service_account_id: string`

        - `user_agent: string`

      - `ScimDirectorySyncActor object`

        - `type: optional "scim_directory_sync_actor"`

          default: scim_directory_sync_actor

        - `directory_id: string`

        - `workos_event_id: string`

        - `idp_connection_type: optional string or null`

      - `FederatedIdentityActor object`

        A federated external workload authenticated via a verified OIDC token.

        Carries the verified issuer, subject, and audience claims from the
        presented JWT.

        - `type: optional "federated_identity_actor"`

          default: federated_identity_actor

        - `issuer: string`

        - `subject: string`

        - `audience: optional array of string`

        - `ip_address: optional string or null`

        - `user_agent: optional string or null`

      - `FederatedActor object`

        An external identity asserted by a trusted provider — a cloud-provider
        gateway or a customer-registered federation issuer — acting without an
        Anthropic-provisioned account or service account.

        - `type: optional "federated_actor"`

          default: federated_actor

        - `provider: Aws or Azure or Gcp or Oidc`

          - `Aws object`

            Asserting party: the AWS account the organization is bound to.

            - `type: optional "aws"`

              default: aws

            - `account_id: string`

            - `signed_principal: string`

              The AWS-signed ARN of the IAM principal that requested the token.

          - `Azure object`

            Asserting party: the Azure subscription the organization is bound to.

            - `type: optional "azure"`

              default: azure

            - `subscription_id: string`

          - `Gcp object`

            Asserting party: the GCP project the organization is bound to.

            - `type: optional "gcp"`

              default: gcp

            - `project_number: string`

          - `Oidc object`

            Asserting party: a customer-registered OIDC federation issuer.

            - `type: optional "oidc"`

              default: oidc

            - `issuer: optional string or null`

              The federation issuer's URL. Null when the presented credential failed verification.

        - `ip_address: optional string or null`

        - `subject: optional string or null`

          The provider's verified identifier for the caller; its form depends on the provider.

        - `user_agent: optional string or null`

      - `AttestedDeviceActor object`

        An attested mobile device authenticated via Apple App Attest.

        - `type: optional "attested_device_actor"`

          default: attested_device_actor

        - `external_client_id: string`

        - `kid_hash: string`

        - `ip_address: optional string or null`

        - `user_agent: optional string or null`

    - `id: optional string`

      Unique identifier for the activity e.g. 'activity_abcd1234'

    - `created_at: optional string`

      When this activity occurred.

      format: date-time

    - `organization_id: optional string or null`

      Organization ID this activity is associated with

    - `organization_uuid: optional string or null`

      Organization UUID where the activity occurred. Null when the activity is not tied to an organization (for example, login and logout events or calls to the Compliance API).

  - `VerificationProgramApplicationCreated object`

    An organization applied to a verification program.

    - `type: optional "verification_program_application_created"`

      default: verification_program_application_created

    - `actor: APIActor or UserActor or UnauthenticatedUserActor or 9 more`

      - `APIActor object`

        - `type: optional "api_actor"`

          default: api_actor

        - `api_key_id: string`

        - `ip_address: string`

        - `user_agent: string`

      - `UserActor object`

        - `type: optional "user_actor"`

          default: user_actor

        - `email_address: string`

          format: email

        - `ip_address: string`

        - `user_agent: string`

        - `user_id: string`

      - `UnauthenticatedUserActor object`

        - `type: optional "unauthenticated_user_actor"`

          default: unauthenticated_user_actor

        - `ip_address: string`

        - `user_agent: string`

        - `unauthenticated_email_address: optional string or null`

          format: email

      - `AnthropicActor object`

        - `type: optional "anthropic_actor"`

          default: anthropic_actor

        - `email_address: optional string or null`

          format: email

      - `SystemActor object`

        Automated background processing performed by Anthropic systems, acting
        without a user or customer credential.

        - `type: optional "system_actor"`

          default: system_actor

        - `service: optional string or null`

          Name of the automated process that performed the action, when known.

      - `AgentActor object`

        An agent acting under its own identity rather than a user's.

        - `type: optional "agent_actor"`

          default: agent_actor

        - `agent_id: string`

          The agent's ID, such as "cagt_01HX...".

      - `AdminAPIKeyActor object`

        - `type: optional "admin_api_key_actor"`

          default: admin_api_key_actor

        - `admin_api_key_id: string`

        - `ip_address: string`

        - `user_agent: string`

      - `ServiceAccountActor object`

        - `type: optional "service_account_actor"`

          default: service_account_actor

        - `ip_address: string`

        - `service_account_id: string`

        - `user_agent: string`

      - `ScimDirectorySyncActor object`

        - `type: optional "scim_directory_sync_actor"`

          default: scim_directory_sync_actor

        - `directory_id: string`

        - `workos_event_id: string`

        - `idp_connection_type: optional string or null`

      - `FederatedIdentityActor object`

        A federated external workload authenticated via a verified OIDC token.

        Carries the verified issuer, subject, and audience claims from the
        presented JWT.

        - `type: optional "federated_identity_actor"`

          default: federated_identity_actor

        - `issuer: string`

        - `subject: string`

        - `audience: optional array of string`

        - `ip_address: optional string or null`

        - `user_agent: optional string or null`

      - `FederatedActor object`

        An external identity asserted by a trusted provider — a cloud-provider
        gateway or a customer-registered federation issuer — acting without an
        Anthropic-provisioned account or service account.

        - `type: optional "federated_actor"`

          default: federated_actor

        - `provider: Aws or Azure or Gcp or Oidc`

          - `Aws object`

            Asserting party: the AWS account the organization is bound to.

            - `type: optional "aws"`

              default: aws

            - `account_id: string`

            - `signed_principal: string`

              The AWS-signed ARN of the IAM principal that requested the token.

          - `Azure object`

            Asserting party: the Azure subscription the organization is bound to.

            - `type: optional "azure"`

              default: azure

            - `subscription_id: string`

          - `Gcp object`

            Asserting party: the GCP project the organization is bound to.

            - `type: optional "gcp"`

              default: gcp

            - `project_number: string`

          - `Oidc object`

            Asserting party: a customer-registered OIDC federation issuer.

            - `type: optional "oidc"`

              default: oidc

            - `issuer: optional string or null`

              The federation issuer's URL. Null when the presented credential failed verification.

        - `ip_address: optional string or null`

        - `subject: optional string or null`

          The provider's verified identifier for the caller; its form depends on the provider.

        - `user_agent: optional string or null`

      - `AttestedDeviceActor object`

        An attested mobile device authenticated via Apple App Attest.

        - `type: optional "attested_device_actor"`

          default: attested_device_actor

        - `external_client_id: string`

        - `kid_hash: string`

        - `ip_address: optional string or null`

        - `user_agent: optional string or null`

    - `program_slug: string`

      The verification program the organization applied to.

    - `id: optional string`

      Unique identifier for the activity e.g. 'activity_abcd1234'

    - `created_at: optional string`

      When this activity occurred.

      format: date-time

    - `organization_id: optional string or null`

      Organization ID this activity is associated with

    - `organization_uuid: optional string or null`

      Organization UUID where the activity occurred. Null when the activity is not tied to an organization (for example, login and logout events or calls to the Compliance API).

  - `VerificationProgramRoleInviteSent object`

    A person was invited by email to hold a role in the organization's verification program.

    - `type: optional "verification_program_role_invite_sent"`

      default: verification_program_role_invite_sent

    - `actor: APIActor or UserActor or UnauthenticatedUserActor or 9 more`

      - `APIActor object`

        - `type: optional "api_actor"`

          default: api_actor

        - `api_key_id: string`

        - `ip_address: string`

        - `user_agent: string`

      - `UserActor object`

        - `type: optional "user_actor"`

          default: user_actor

        - `email_address: string`

          format: email

        - `ip_address: string`

        - `user_agent: string`

        - `user_id: string`

      - `UnauthenticatedUserActor object`

        - `type: optional "unauthenticated_user_actor"`

          default: unauthenticated_user_actor

        - `ip_address: string`

        - `user_agent: string`

        - `unauthenticated_email_address: optional string or null`

          format: email

      - `AnthropicActor object`

        - `type: optional "anthropic_actor"`

          default: anthropic_actor

        - `email_address: optional string or null`

          format: email

      - `SystemActor object`

        Automated background processing performed by Anthropic systems, acting
        without a user or customer credential.

        - `type: optional "system_actor"`

          default: system_actor

        - `service: optional string or null`

          Name of the automated process that performed the action, when known.

      - `AgentActor object`

        An agent acting under its own identity rather than a user's.

        - `type: optional "agent_actor"`

          default: agent_actor

        - `agent_id: string`

          The agent's ID, such as "cagt_01HX...".

      - `AdminAPIKeyActor object`

        - `type: optional "admin_api_key_actor"`

          default: admin_api_key_actor

        - `admin_api_key_id: string`

        - `ip_address: string`

        - `user_agent: string`

      - `ServiceAccountActor object`

        - `type: optional "service_account_actor"`

          default: service_account_actor

        - `ip_address: string`

        - `service_account_id: string`

        - `user_agent: string`

      - `ScimDirectorySyncActor object`

        - `type: optional "scim_directory_sync_actor"`

          default: scim_directory_sync_actor

        - `directory_id: string`

        - `workos_event_id: string`

        - `idp_connection_type: optional string or null`

      - `FederatedIdentityActor object`

        A federated external workload authenticated via a verified OIDC token.

        Carries the verified issuer, subject, and audience claims from the
        presented JWT.

        - `type: optional "federated_identity_actor"`

          default: federated_identity_actor

        - `issuer: string`

        - `subject: string`

        - `audience: optional array of string`

        - `ip_address: optional string or null`

        - `user_agent: optional string or null`

      - `FederatedActor object`

        An external identity asserted by a trusted provider — a cloud-provider
        gateway or a customer-registered federation issuer — acting without an
        Anthropic-provisioned account or service account.

        - `type: optional "federated_actor"`

          default: federated_actor

        - `provider: Aws or Azure or Gcp or Oidc`

          - `Aws object`

            Asserting party: the AWS account the organization is bound to.

            - `type: optional "aws"`

              default: aws

            - `account_id: string`

            - `signed_principal: string`

              The AWS-signed ARN of the IAM principal that requested the token.

          - `Azure object`

            Asserting party: the Azure subscription the organization is bound to.

            - `type: optional "azure"`

              default: azure

            - `subscription_id: string`

          - `Gcp object`

            Asserting party: the GCP project the organization is bound to.

            - `type: optional "gcp"`

              default: gcp

            - `project_number: string`

          - `Oidc object`

            Asserting party: a customer-registered OIDC federation issuer.

            - `type: optional "oidc"`

              default: oidc

            - `issuer: optional string or null`

              The federation issuer's URL. Null when the presented credential failed verification.

        - `ip_address: optional string or null`

        - `subject: optional string or null`

          The provider's verified identifier for the caller; its form depends on the provider.

        - `user_agent: optional string or null`

      - `AttestedDeviceActor object`

        An attested mobile device authenticated via Apple App Attest.

        - `type: optional "attested_device_actor"`

          default: attested_device_actor

        - `external_client_id: string`

        - `kid_hash: string`

        - `ip_address: optional string or null`

        - `user_agent: optional string or null`

    - `program_slug: string`

      The verification program the role belongs to.

    - `role: "accountable_officer" or "unspecified"`

      The role the person was invited to hold (values may be added over time): `accountable_officer`.

      - `"accountable_officer"`

      - `"unspecified"`

    - `id: optional string`

      Unique identifier for the activity e.g. 'activity_abcd1234'

    - `created_at: optional string`

      When this activity occurred.

      format: date-time

    - `organization_id: optional string or null`

      Organization ID this activity is associated with

    - `organization_uuid: optional string or null`

      Organization UUID where the activity occurred. Null when the activity is not tied to an organization (for example, login and logout events or calls to the Compliance API).

  - `WorkspaceMemberSpendLimitCreated object`

    A per-member or workspace-default Claude Code spend limit was created.

    - `type: optional "workspace_member_spend_limit_created"`

      default: workspace_member_spend_limit_created

    - `actor: APIActor or UserActor or UnauthenticatedUserActor or 9 more`

      - `APIActor object`

        - `type: optional "api_actor"`

          default: api_actor

        - `api_key_id: string`

        - `ip_address: string`

        - `user_agent: string`

      - `UserActor object`

        - `type: optional "user_actor"`

          default: user_actor

        - `email_address: string`

          format: email

        - `ip_address: string`

        - `user_agent: string`

        - `user_id: string`

      - `UnauthenticatedUserActor object`

        - `type: optional "unauthenticated_user_actor"`

          default: unauthenticated_user_actor

        - `ip_address: string`

        - `user_agent: string`

        - `unauthenticated_email_address: optional string or null`

          format: email

      - `AnthropicActor object`

        - `type: optional "anthropic_actor"`

          default: anthropic_actor

        - `email_address: optional string or null`

          format: email

      - `SystemActor object`

        Automated background processing performed by Anthropic systems, acting
        without a user or customer credential.

        - `type: optional "system_actor"`

          default: system_actor

        - `service: optional string or null`

          Name of the automated process that performed the action, when known.

      - `AgentActor object`

        An agent acting under its own identity rather than a user's.

        - `type: optional "agent_actor"`

          default: agent_actor

        - `agent_id: string`

          The agent's ID, such as "cagt_01HX...".

      - `AdminAPIKeyActor object`

        - `type: optional "admin_api_key_actor"`

          default: admin_api_key_actor

        - `admin_api_key_id: string`

        - `ip_address: string`

        - `user_agent: string`

      - `ServiceAccountActor object`

        - `type: optional "service_account_actor"`

          default: service_account_actor

        - `ip_address: string`

        - `service_account_id: string`

        - `user_agent: string`

      - `ScimDirectorySyncActor object`

        - `type: optional "scim_directory_sync_actor"`

          default: scim_directory_sync_actor

        - `directory_id: string`

        - `workos_event_id: string`

        - `idp_connection_type: optional string or null`

      - `FederatedIdentityActor object`

        A federated external workload authenticated via a verified OIDC token.

        Carries the verified issuer, subject, and audience claims from the
        presented JWT.

        - `type: optional "federated_identity_actor"`

          default: federated_identity_actor

        - `issuer: string`

        - `subject: string`

        - `audience: optional array of string`

        - `ip_address: optional string or null`

        - `user_agent: optional string or null`

      - `FederatedActor object`

        An external identity asserted by a trusted provider — a cloud-provider
        gateway or a customer-registered federation issuer — acting without an
        Anthropic-provisioned account or service account.

        - `type: optional "federated_actor"`

          default: federated_actor

        - `provider: Aws or Azure or Gcp or Oidc`

          - `Aws object`

            Asserting party: the AWS account the organization is bound to.

            - `type: optional "aws"`

              default: aws

            - `account_id: string`

            - `signed_principal: string`

              The AWS-signed ARN of the IAM principal that requested the token.

          - `Azure object`

            Asserting party: the Azure subscription the organization is bound to.

            - `type: optional "azure"`

              default: azure

            - `subscription_id: string`

          - `Gcp object`

            Asserting party: the GCP project the organization is bound to.

            - `type: optional "gcp"`

              default: gcp

            - `project_number: string`

          - `Oidc object`

            Asserting party: a customer-registered OIDC federation issuer.

            - `type: optional "oidc"`

              default: oidc

            - `issuer: optional string or null`

              The federation issuer's URL. Null when the presented credential failed verification.

        - `ip_address: optional string or null`

        - `subject: optional string or null`

          The provider's verified identifier for the caller; its form depends on the provider.

        - `user_agent: optional string or null`

      - `AttestedDeviceActor object`

        An attested mobile device authenticated via Apple App Attest.

        - `type: optional "attested_device_actor"`

          default: attested_device_actor

        - `external_client_id: string`

        - `kid_hash: string`

        - `ip_address: optional string or null`

        - `user_agent: optional string or null`

    - `id: optional string`

      Unique identifier for the activity e.g. 'activity_abcd1234'

    - `account_id: optional string or null`

      Tagged ID of the user (null for workspace-wide default).

    - `created_at: optional string`

      When this activity occurred.

      format: date-time

    - `limit_action: optional string or null`

      The action taken when the limit is reached.

    - `limit_usd: optional number or null`

      The spend limit threshold in USD cents.

    - `organization_id: optional string or null`

      Organization ID this activity is associated with

    - `organization_uuid: optional string or null`

      Organization UUID where the activity occurred. Null when the activity is not tied to an organization (for example, login and logout events or calls to the Compliance API).

    - `workspace_id: optional string or null`

      Tagged ID of the workspace.

  - `WorkspaceMemberSpendLimitDeleted object`

    A per-member or workspace-default Claude Code spend limit was deleted.

    - `type: optional "workspace_member_spend_limit_deleted"`

      default: workspace_member_spend_limit_deleted

    - `actor: APIActor or UserActor or UnauthenticatedUserActor or 9 more`

      - `APIActor object`

        - `type: optional "api_actor"`

          default: api_actor

        - `api_key_id: string`

        - `ip_address: string`

        - `user_agent: string`

      - `UserActor object`

        - `type: optional "user_actor"`

          default: user_actor

        - `email_address: string`

          format: email

        - `ip_address: string`

        - `user_agent: string`

        - `user_id: string`

      - `UnauthenticatedUserActor object`

        - `type: optional "unauthenticated_user_actor"`

          default: unauthenticated_user_actor

        - `ip_address: string`

        - `user_agent: string`

        - `unauthenticated_email_address: optional string or null`

          format: email

      - `AnthropicActor object`

        - `type: optional "anthropic_actor"`

          default: anthropic_actor

        - `email_address: optional string or null`

          format: email

      - `SystemActor object`

        Automated background processing performed by Anthropic systems, acting
        without a user or customer credential.

        - `type: optional "system_actor"`

          default: system_actor

        - `service: optional string or null`

          Name of the automated process that performed the action, when known.

      - `AgentActor object`

        An agent acting under its own identity rather than a user's.

        - `type: optional "agent_actor"`

          default: agent_actor

        - `agent_id: string`

          The agent's ID, such as "cagt_01HX...".

      - `AdminAPIKeyActor object`

        - `type: optional "admin_api_key_actor"`

          default: admin_api_key_actor

        - `admin_api_key_id: string`

        - `ip_address: string`

        - `user_agent: string`

      - `ServiceAccountActor object`

        - `type: optional "service_account_actor"`

          default: service_account_actor

        - `ip_address: string`

        - `service_account_id: string`

        - `user_agent: string`

      - `ScimDirectorySyncActor object`

        - `type: optional "scim_directory_sync_actor"`

          default: scim_directory_sync_actor

        - `directory_id: string`

        - `workos_event_id: string`

        - `idp_connection_type: optional string or null`

      - `FederatedIdentityActor object`

        A federated external workload authenticated via a verified OIDC token.

        Carries the verified issuer, subject, and audience claims from the
        presented JWT.

        - `type: optional "federated_identity_actor"`

          default: federated_identity_actor

        - `issuer: string`

        - `subject: string`

        - `audience: optional array of string`

        - `ip_address: optional string or null`

        - `user_agent: optional string or null`

      - `FederatedActor object`

        An external identity asserted by a trusted provider — a cloud-provider
        gateway or a customer-registered federation issuer — acting without an
        Anthropic-provisioned account or service account.

        - `type: optional "federated_actor"`

          default: federated_actor

        - `provider: Aws or Azure or Gcp or Oidc`

          - `Aws object`

            Asserting party: the AWS account the organization is bound to.

            - `type: optional "aws"`

              default: aws

            - `account_id: string`

            - `signed_principal: string`

              The AWS-signed ARN of the IAM principal that requested the token.

          - `Azure object`

            Asserting party: the Azure subscription the organization is bound to.

            - `type: optional "azure"`

              default: azure

            - `subscription_id: string`

          - `Gcp object`

            Asserting party: the GCP project the organization is bound to.

            - `type: optional "gcp"`

              default: gcp

            - `project_number: string`

          - `Oidc object`

            Asserting party: a customer-registered OIDC federation issuer.

            - `type: optional "oidc"`

              default: oidc

            - `issuer: optional string or null`

              The federation issuer's URL. Null when the presented credential failed verification.

        - `ip_address: optional string or null`

        - `subject: optional string or null`

          The provider's verified identifier for the caller; its form depends on the provider.

        - `user_agent: optional string or null`

      - `AttestedDeviceActor object`

        An attested mobile device authenticated via Apple App Attest.

        - `type: optional "attested_device_actor"`

          default: attested_device_actor

        - `external_client_id: string`

        - `kid_hash: string`

        - `ip_address: optional string or null`

        - `user_agent: optional string or null`

    - `id: optional string`

      Unique identifier for the activity e.g. 'activity_abcd1234'

    - `account_id: optional string or null`

      Tagged ID of the user (null for workspace-wide default).

    - `created_at: optional string`

      When this activity occurred.

      format: date-time

    - `organization_id: optional string or null`

      Organization ID this activity is associated with

    - `organization_uuid: optional string or null`

      Organization UUID where the activity occurred. Null when the activity is not tied to an organization (for example, login and logout events or calls to the Compliance API).

    - `spend_limit_id: optional string or null`

      UUID of the deleted spend limit.

    - `workspace_id: optional string or null`

      Tagged ID of the workspace.

  - `WorkspaceMemberSpendLimitUpdated object`

    A per-member Claude Code spend limit amount was updated.

    - `type: optional "workspace_member_spend_limit_updated"`

      default: workspace_member_spend_limit_updated

    - `actor: APIActor or UserActor or UnauthenticatedUserActor or 9 more`

      - `APIActor object`

        - `type: optional "api_actor"`

          default: api_actor

        - `api_key_id: string`

        - `ip_address: string`

        - `user_agent: string`

      - `UserActor object`

        - `type: optional "user_actor"`

          default: user_actor

        - `email_address: string`

          format: email

        - `ip_address: string`

        - `user_agent: string`

        - `user_id: string`

      - `UnauthenticatedUserActor object`

        - `type: optional "unauthenticated_user_actor"`

          default: unauthenticated_user_actor

        - `ip_address: string`

        - `user_agent: string`

        - `unauthenticated_email_address: optional string or null`

          format: email

      - `AnthropicActor object`

        - `type: optional "anthropic_actor"`

          default: anthropic_actor

        - `email_address: optional string or null`

          format: email

      - `SystemActor object`

        Automated background processing performed by Anthropic systems, acting
        without a user or customer credential.

        - `type: optional "system_actor"`

          default: system_actor

        - `service: optional string or null`

          Name of the automated process that performed the action, when known.

      - `AgentActor object`

        An agent acting under its own identity rather than a user's.

        - `type: optional "agent_actor"`

          default: agent_actor

        - `agent_id: string`

          The agent's ID, such as "cagt_01HX...".

      - `AdminAPIKeyActor object`

        - `type: optional "admin_api_key_actor"`

          default: admin_api_key_actor

        - `admin_api_key_id: string`

        - `ip_address: string`

        - `user_agent: string`

      - `ServiceAccountActor object`

        - `type: optional "service_account_actor"`

          default: service_account_actor

        - `ip_address: string`

        - `service_account_id: string`

        - `user_agent: string`

      - `ScimDirectorySyncActor object`

        - `type: optional "scim_directory_sync_actor"`

          default: scim_directory_sync_actor

        - `directory_id: string`

        - `workos_event_id: string`

        - `idp_connection_type: optional string or null`

      - `FederatedIdentityActor object`

        A federated external workload authenticated via a verified OIDC token.

        Carries the verified issuer, subject, and audience claims from the
        presented JWT.

        - `type: optional "federated_identity_actor"`

          default: federated_identity_actor

        - `issuer: string`

        - `subject: string`

        - `audience: optional array of string`

        - `ip_address: optional string or null`

        - `user_agent: optional string or null`

      - `FederatedActor object`

        An external identity asserted by a trusted provider — a cloud-provider
        gateway or a customer-registered federation issuer — acting without an
        Anthropic-provisioned account or service account.

        - `type: optional "federated_actor"`

          default: federated_actor

        - `provider: Aws or Azure or Gcp or Oidc`

          - `Aws object`

            Asserting party: the AWS account the organization is bound to.

            - `type: optional "aws"`

              default: aws

            - `account_id: string`

            - `signed_principal: string`

              The AWS-signed ARN of the IAM principal that requested the token.

          - `Azure object`

            Asserting party: the Azure subscription the organization is bound to.

            - `type: optional "azure"`

              default: azure

            - `subscription_id: string`

          - `Gcp object`

            Asserting party: the GCP project the organization is bound to.

            - `type: optional "gcp"`

              default: gcp

            - `project_number: string`

          - `Oidc object`

            Asserting party: a customer-registered OIDC federation issuer.

            - `type: optional "oidc"`

              default: oidc

            - `issuer: optional string or null`

              The federation issuer's URL. Null when the presented credential failed verification.

        - `ip_address: optional string or null`

        - `subject: optional string or null`

          The provider's verified identifier for the caller; its form depends on the provider.

        - `user_agent: optional string or null`

      - `AttestedDeviceActor object`

        An attested mobile device authenticated via Apple App Attest.

        - `type: optional "attested_device_actor"`

          default: attested_device_actor

        - `external_client_id: string`

        - `kid_hash: string`

        - `ip_address: optional string or null`

        - `user_agent: optional string or null`

    - `id: optional string`

      Unique identifier for the activity e.g. 'activity_abcd1234'

    - `account_id: optional string or null`

      Tagged ID of the user (null for workspace-wide default).

    - `created_at: optional string`

      When this activity occurred.

      format: date-time

    - `new_limit_usd: optional number or null`

      The new spend limit threshold in USD cents.

    - `organization_id: optional string or null`

      Organization ID this activity is associated with

    - `organization_uuid: optional string or null`

      Organization UUID where the activity occurred. Null when the activity is not tied to an organization (for example, login and logout events or calls to the Compliance API).

    - `spend_limit_id: optional string or null`

      UUID of the spend limit.

    - `workspace_id: optional string or null`

      Tagged ID of the workspace.

  - `WorkspaceSpendLimitAlertEmailsUpdated object`

    Spend limit alert email recipients were updated for a workspace.

    - `type: optional "workspace_spend_limit_alert_emails_updated"`

      default: workspace_spend_limit_alert_emails_updated

    - `actor: APIActor or UserActor or UnauthenticatedUserActor or 9 more`

      - `APIActor object`

        - `type: optional "api_actor"`

          default: api_actor

        - `api_key_id: string`

        - `ip_address: string`

        - `user_agent: string`

      - `UserActor object`

        - `type: optional "user_actor"`

          default: user_actor

        - `email_address: string`

          format: email

        - `ip_address: string`

        - `user_agent: string`

        - `user_id: string`

      - `UnauthenticatedUserActor object`

        - `type: optional "unauthenticated_user_actor"`

          default: unauthenticated_user_actor

        - `ip_address: string`

        - `user_agent: string`

        - `unauthenticated_email_address: optional string or null`

          format: email

      - `AnthropicActor object`

        - `type: optional "anthropic_actor"`

          default: anthropic_actor

        - `email_address: optional string or null`

          format: email

      - `SystemActor object`

        Automated background processing performed by Anthropic systems, acting
        without a user or customer credential.

        - `type: optional "system_actor"`

          default: system_actor

        - `service: optional string or null`

          Name of the automated process that performed the action, when known.

      - `AgentActor object`

        An agent acting under its own identity rather than a user's.

        - `type: optional "agent_actor"`

          default: agent_actor

        - `agent_id: string`

          The agent's ID, such as "cagt_01HX...".

      - `AdminAPIKeyActor object`

        - `type: optional "admin_api_key_actor"`

          default: admin_api_key_actor

        - `admin_api_key_id: string`

        - `ip_address: string`

        - `user_agent: string`

      - `ServiceAccountActor object`

        - `type: optional "service_account_actor"`

          default: service_account_actor

        - `ip_address: string`

        - `service_account_id: string`

        - `user_agent: string`

      - `ScimDirectorySyncActor object`

        - `type: optional "scim_directory_sync_actor"`

          default: scim_directory_sync_actor

        - `directory_id: string`

        - `workos_event_id: string`

        - `idp_connection_type: optional string or null`

      - `FederatedIdentityActor object`

        A federated external workload authenticated via a verified OIDC token.

        Carries the verified issuer, subject, and audience claims from the
        presented JWT.

        - `type: optional "federated_identity_actor"`

          default: federated_identity_actor

        - `issuer: string`

        - `subject: string`

        - `audience: optional array of string`

        - `ip_address: optional string or null`

        - `user_agent: optional string or null`

      - `FederatedActor object`

        An external identity asserted by a trusted provider — a cloud-provider
        gateway or a customer-registered federation issuer — acting without an
        Anthropic-provisioned account or service account.

        - `type: optional "federated_actor"`

          default: federated_actor

        - `provider: Aws or Azure or Gcp or Oidc`

          - `Aws object`

            Asserting party: the AWS account the organization is bound to.

            - `type: optional "aws"`

              default: aws

            - `account_id: string`

            - `signed_principal: string`

              The AWS-signed ARN of the IAM principal that requested the token.

          - `Azure object`

            Asserting party: the Azure subscription the organization is bound to.

            - `type: optional "azure"`

              default: azure

            - `subscription_id: string`

          - `Gcp object`

            Asserting party: the GCP project the organization is bound to.

            - `type: optional "gcp"`

              default: gcp

            - `project_number: string`

          - `Oidc object`

            Asserting party: a customer-registered OIDC federation issuer.

            - `type: optional "oidc"`

              default: oidc

            - `issuer: optional string or null`

              The federation issuer's URL. Null when the presented credential failed verification.

        - `ip_address: optional string or null`

        - `subject: optional string or null`

          The provider's verified identifier for the caller; its form depends on the provider.

        - `user_agent: optional string or null`

      - `AttestedDeviceActor object`

        An attested mobile device authenticated via Apple App Attest.

        - `type: optional "attested_device_actor"`

          default: attested_device_actor

        - `external_client_id: string`

        - `kid_hash: string`

        - `ip_address: optional string or null`

        - `user_agent: optional string or null`

    - `id: optional string`

      Unique identifier for the activity e.g. 'activity_abcd1234'

    - `alert_emails: optional array of string or null`

      Updated list of alert email addresses.

    - `created_at: optional string`

      When this activity occurred.

      format: date-time

    - `organization_id: optional string or null`

      Organization ID this activity is associated with

    - `organization_uuid: optional string or null`

      Organization UUID where the activity occurred. Null when the activity is not tied to an organization (for example, login and logout events or calls to the Compliance API).

    - `workspace_id: optional string or null`

      Tagged ID of the workspace.

  - `WorkspaceSpendLimitCreated object`

    A workspace-level API spend limit was created.

    - `type: optional "workspace_spend_limit_created"`

      default: workspace_spend_limit_created

    - `actor: APIActor or UserActor or UnauthenticatedUserActor or 9 more`

      - `APIActor object`

        - `type: optional "api_actor"`

          default: api_actor

        - `api_key_id: string`

        - `ip_address: string`

        - `user_agent: string`

      - `UserActor object`

        - `type: optional "user_actor"`

          default: user_actor

        - `email_address: string`

          format: email

        - `ip_address: string`

        - `user_agent: string`

        - `user_id: string`

      - `UnauthenticatedUserActor object`

        - `type: optional "unauthenticated_user_actor"`

          default: unauthenticated_user_actor

        - `ip_address: string`

        - `user_agent: string`

        - `unauthenticated_email_address: optional string or null`

          format: email

      - `AnthropicActor object`

        - `type: optional "anthropic_actor"`

          default: anthropic_actor

        - `email_address: optional string or null`

          format: email

      - `SystemActor object`

        Automated background processing performed by Anthropic systems, acting
        without a user or customer credential.

        - `type: optional "system_actor"`

          default: system_actor

        - `service: optional string or null`

          Name of the automated process that performed the action, when known.

      - `AgentActor object`

        An agent acting under its own identity rather than a user's.

        - `type: optional "agent_actor"`

          default: agent_actor

        - `agent_id: string`

          The agent's ID, such as "cagt_01HX...".

      - `AdminAPIKeyActor object`

        - `type: optional "admin_api_key_actor"`

          default: admin_api_key_actor

        - `admin_api_key_id: string`

        - `ip_address: string`

        - `user_agent: string`

      - `ServiceAccountActor object`

        - `type: optional "service_account_actor"`

          default: service_account_actor

        - `ip_address: string`

        - `service_account_id: string`

        - `user_agent: string`

      - `ScimDirectorySyncActor object`

        - `type: optional "scim_directory_sync_actor"`

          default: scim_directory_sync_actor

        - `directory_id: string`

        - `workos_event_id: string`

        - `idp_connection_type: optional string or null`

      - `FederatedIdentityActor object`

        A federated external workload authenticated via a verified OIDC token.

        Carries the verified issuer, subject, and audience claims from the
        presented JWT.

        - `type: optional "federated_identity_actor"`

          default: federated_identity_actor

        - `issuer: string`

        - `subject: string`

        - `audience: optional array of string`

        - `ip_address: optional string or null`

        - `user_agent: optional string or null`

      - `FederatedActor object`

        An external identity asserted by a trusted provider — a cloud-provider
        gateway or a customer-registered federation issuer — acting without an
        Anthropic-provisioned account or service account.

        - `type: optional "federated_actor"`

          default: federated_actor

        - `provider: Aws or Azure or Gcp or Oidc`

          - `Aws object`

            Asserting party: the AWS account the organization is bound to.

            - `type: optional "aws"`

              default: aws

            - `account_id: string`

            - `signed_principal: string`

              The AWS-signed ARN of the IAM principal that requested the token.

          - `Azure object`

            Asserting party: the Azure subscription the organization is bound to.

            - `type: optional "azure"`

              default: azure

            - `subscription_id: string`

          - `Gcp object`

            Asserting party: the GCP project the organization is bound to.

            - `type: optional "gcp"`

              default: gcp

            - `project_number: string`

          - `Oidc object`

            Asserting party: a customer-registered OIDC federation issuer.

            - `type: optional "oidc"`

              default: oidc

            - `issuer: optional string or null`

              The federation issuer's URL. Null when the presented credential failed verification.

        - `ip_address: optional string or null`

        - `subject: optional string or null`

          The provider's verified identifier for the caller; its form depends on the provider.

        - `user_agent: optional string or null`

      - `AttestedDeviceActor object`

        An attested mobile device authenticated via Apple App Attest.

        - `type: optional "attested_device_actor"`

          default: attested_device_actor

        - `external_client_id: string`

        - `kid_hash: string`

        - `ip_address: optional string or null`

        - `user_agent: optional string or null`

    - `id: optional string`

      Unique identifier for the activity e.g. 'activity_abcd1234'

    - `created_at: optional string`

      When this activity occurred.

      format: date-time

    - `limit_action: optional string or null`

      The action taken when the limit is reached (notify_only or notify_and_pause).

    - `limit_usd: optional number or null`

      The spend limit threshold in USD cents.

    - `organization_id: optional string or null`

      Organization ID this activity is associated with

    - `organization_uuid: optional string or null`

      Organization UUID where the activity occurred. Null when the activity is not tied to an organization (for example, login and logout events or calls to the Compliance API).

    - `request_source: optional "admin_api" or "console" or "unspecified" or null`

      Where the change was made: "console" (in the Claude Console) or "admin_api" (through the Admin API).

      - `"admin_api"`

      - `"console"`

      - `"unspecified"`

    - `tagged_spend_limit_id: optional string or null`

      Tagged ID of the spend limit (for example "spl_01..."), as the Admin API returns it.

    - `workspace_id: optional string or null`

      Tagged ID of the workspace.

  - `WorkspaceSpendLimitDeleted object`

    A workspace-level API spend limit was deleted.

    - `type: optional "workspace_spend_limit_deleted"`

      default: workspace_spend_limit_deleted

    - `actor: APIActor or UserActor or UnauthenticatedUserActor or 9 more`

      - `APIActor object`

        - `type: optional "api_actor"`

          default: api_actor

        - `api_key_id: string`

        - `ip_address: string`

        - `user_agent: string`

      - `UserActor object`

        - `type: optional "user_actor"`

          default: user_actor

        - `email_address: string`

          format: email

        - `ip_address: string`

        - `user_agent: string`

        - `user_id: string`

      - `UnauthenticatedUserActor object`

        - `type: optional "unauthenticated_user_actor"`

          default: unauthenticated_user_actor

        - `ip_address: string`

        - `user_agent: string`

        - `unauthenticated_email_address: optional string or null`

          format: email

      - `AnthropicActor object`

        - `type: optional "anthropic_actor"`

          default: anthropic_actor

        - `email_address: optional string or null`

          format: email

      - `SystemActor object`

        Automated background processing performed by Anthropic systems, acting
        without a user or customer credential.

        - `type: optional "system_actor"`

          default: system_actor

        - `service: optional string or null`

          Name of the automated process that performed the action, when known.

      - `AgentActor object`

        An agent acting under its own identity rather than a user's.

        - `type: optional "agent_actor"`

          default: agent_actor

        - `agent_id: string`

          The agent's ID, such as "cagt_01HX...".

      - `AdminAPIKeyActor object`

        - `type: optional "admin_api_key_actor"`

          default: admin_api_key_actor

        - `admin_api_key_id: string`

        - `ip_address: string`

        - `user_agent: string`

      - `ServiceAccountActor object`

        - `type: optional "service_account_actor"`

          default: service_account_actor

        - `ip_address: string`

        - `service_account_id: string`

        - `user_agent: string`

      - `ScimDirectorySyncActor object`

        - `type: optional "scim_directory_sync_actor"`

          default: scim_directory_sync_actor

        - `directory_id: string`

        - `workos_event_id: string`

        - `idp_connection_type: optional string or null`

      - `FederatedIdentityActor object`

        A federated external workload authenticated via a verified OIDC token.

        Carries the verified issuer, subject, and audience claims from the
        presented JWT.

        - `type: optional "federated_identity_actor"`

          default: federated_identity_actor

        - `issuer: string`

        - `subject: string`

        - `audience: optional array of string`

        - `ip_address: optional string or null`

        - `user_agent: optional string or null`

      - `FederatedActor object`

        An external identity asserted by a trusted provider — a cloud-provider
        gateway or a customer-registered federation issuer — acting without an
        Anthropic-provisioned account or service account.

        - `type: optional "federated_actor"`

          default: federated_actor

        - `provider: Aws or Azure or Gcp or Oidc`

          - `Aws object`

            Asserting party: the AWS account the organization is bound to.

            - `type: optional "aws"`

              default: aws

            - `account_id: string`

            - `signed_principal: string`

              The AWS-signed ARN of the IAM principal that requested the token.

          - `Azure object`

            Asserting party: the Azure subscription the organization is bound to.

            - `type: optional "azure"`

              default: azure

            - `subscription_id: string`

          - `Gcp object`

            Asserting party: the GCP project the organization is bound to.

            - `type: optional "gcp"`

              default: gcp

            - `project_number: string`

          - `Oidc object`

            Asserting party: a customer-registered OIDC federation issuer.

            - `type: optional "oidc"`

              default: oidc

            - `issuer: optional string or null`

              The federation issuer's URL. Null when the presented credential failed verification.

        - `ip_address: optional string or null`

        - `subject: optional string or null`

          The provider's verified identifier for the caller; its form depends on the provider.

        - `user_agent: optional string or null`

      - `AttestedDeviceActor object`

        An attested mobile device authenticated via Apple App Attest.

        - `type: optional "attested_device_actor"`

          default: attested_device_actor

        - `external_client_id: string`

        - `kid_hash: string`

        - `ip_address: optional string or null`

        - `user_agent: optional string or null`

    - `id: optional string`

      Unique identifier for the activity e.g. 'activity_abcd1234'

    - `created_at: optional string`

      When this activity occurred.

      format: date-time

    - `organization_id: optional string or null`

      Organization ID this activity is associated with

    - `organization_uuid: optional string or null`

      Organization UUID where the activity occurred. Null when the activity is not tied to an organization (for example, login and logout events or calls to the Compliance API).

    - `request_source: optional "admin_api" or "console" or "unspecified" or null`

      Where the change was made: "console" (in the Claude Console) or "admin_api" (through the Admin API).

      - `"admin_api"`

      - `"console"`

      - `"unspecified"`

    - `spend_limit_id: optional string or null`

      UUID of the deleted spend limit.

    - `tagged_spend_limit_id: optional string or null`

      Tagged ID of the spend limit (for example "spl_01..."), as the Admin API returns it.

    - `workspace_id: optional string or null`

      Tagged ID of the workspace.

  - `WorkspaceSpendLimitUpdated object`

    The amount of a workspace-level API spend limit was changed.

    - `type: optional "workspace_spend_limit_updated"`

      default: workspace_spend_limit_updated

    - `actor: APIActor or UserActor or UnauthenticatedUserActor or 9 more`

      - `APIActor object`

        - `type: optional "api_actor"`

          default: api_actor

        - `api_key_id: string`

        - `ip_address: string`

        - `user_agent: string`

      - `UserActor object`

        - `type: optional "user_actor"`

          default: user_actor

        - `email_address: string`

          format: email

        - `ip_address: string`

        - `user_agent: string`

        - `user_id: string`

      - `UnauthenticatedUserActor object`

        - `type: optional "unauthenticated_user_actor"`

          default: unauthenticated_user_actor

        - `ip_address: string`

        - `user_agent: string`

        - `unauthenticated_email_address: optional string or null`

          format: email

      - `AnthropicActor object`

        - `type: optional "anthropic_actor"`

          default: anthropic_actor

        - `email_address: optional string or null`

          format: email

      - `SystemActor object`

        Automated background processing performed by Anthropic systems, acting
        without a user or customer credential.

        - `type: optional "system_actor"`

          default: system_actor

        - `service: optional string or null`

          Name of the automated process that performed the action, when known.

      - `AgentActor object`

        An agent acting under its own identity rather than a user's.

        - `type: optional "agent_actor"`

          default: agent_actor

        - `agent_id: string`

          The agent's ID, such as "cagt_01HX...".

      - `AdminAPIKeyActor object`

        - `type: optional "admin_api_key_actor"`

          default: admin_api_key_actor

        - `admin_api_key_id: string`

        - `ip_address: string`

        - `user_agent: string`

      - `ServiceAccountActor object`

        - `type: optional "service_account_actor"`

          default: service_account_actor

        - `ip_address: string`

        - `service_account_id: string`

        - `user_agent: string`

      - `ScimDirectorySyncActor object`

        - `type: optional "scim_directory_sync_actor"`

          default: scim_directory_sync_actor

        - `directory_id: string`

        - `workos_event_id: string`

        - `idp_connection_type: optional string or null`

      - `FederatedIdentityActor object`

        A federated external workload authenticated via a verified OIDC token.

        Carries the verified issuer, subject, and audience claims from the
        presented JWT.

        - `type: optional "federated_identity_actor"`

          default: federated_identity_actor

        - `issuer: string`

        - `subject: string`

        - `audience: optional array of string`

        - `ip_address: optional string or null`

        - `user_agent: optional string or null`

      - `FederatedActor object`

        An external identity asserted by a trusted provider — a cloud-provider
        gateway or a customer-registered federation issuer — acting without an
        Anthropic-provisioned account or service account.

        - `type: optional "federated_actor"`

          default: federated_actor

        - `provider: Aws or Azure or Gcp or Oidc`

          - `Aws object`

            Asserting party: the AWS account the organization is bound to.

            - `type: optional "aws"`

              default: aws

            - `account_id: string`

            - `signed_principal: string`

              The AWS-signed ARN of the IAM principal that requested the token.

          - `Azure object`

            Asserting party: the Azure subscription the organization is bound to.

            - `type: optional "azure"`

              default: azure

            - `subscription_id: string`

          - `Gcp object`

            Asserting party: the GCP project the organization is bound to.

            - `type: optional "gcp"`

              default: gcp

            - `project_number: string`

          - `Oidc object`

            Asserting party: a customer-registered OIDC federation issuer.

            - `type: optional "oidc"`

              default: oidc

            - `issuer: optional string or null`

              The federation issuer's URL. Null when the presented credential failed verification.

        - `ip_address: optional string or null`

        - `subject: optional string or null`

          The provider's verified identifier for the caller; its form depends on the provider.

        - `user_agent: optional string or null`

      - `AttestedDeviceActor object`

        An attested mobile device authenticated via Apple App Attest.

        - `type: optional "attested_device_actor"`

          default: attested_device_actor

        - `external_client_id: string`

        - `kid_hash: string`

        - `ip_address: optional string or null`

        - `user_agent: optional string or null`

    - `id: optional string`

      Unique identifier for the activity e.g. 'activity_abcd1234'

    - `created_at: optional string`

      When this activity occurred.

      format: date-time

    - `limit_action: optional string or null`

      The action taken when the limit is reached (notify_only or notify_and_pause).

    - `limit_usd: optional number or null`

      The spend limit threshold in USD cents after the change.

    - `organization_id: optional string or null`

      Organization ID this activity is associated with

    - `organization_uuid: optional string or null`

      Organization UUID where the activity occurred. Null when the activity is not tied to an organization (for example, login and logout events or calls to the Compliance API).

    - `previous_limit_usd: optional number or null`

      The spend limit threshold in USD cents before the change.

    - `request_source: optional "admin_api" or "console" or "unspecified" or null`

      Where the change was made: "console" (in the Claude Console) or "admin_api" (through the Admin API).

      - `"admin_api"`

      - `"console"`

      - `"unspecified"`

    - `tagged_spend_limit_id: optional string or null`

      Tagged ID of the spend limit (for example "spl_01..."), as the Admin API returns it.

    - `workspace_id: optional string or null`

      Tagged ID of the workspace.

- `first_id: optional string or null`

- `has_more: optional boolean`

  default: false

- `last_id: optional string or null`

### Example

```bash
curl https://api.anthropic.com/v1/compliance/activities \
    -H 'anthropic-version: 2026-10-21' \
    -H "Authorization: Bearer $ANTHROPIC_COMPLIANCE_API_KEY"
```

#### Response (200)

```json
{
  "data": [
    {
      "actor": {
        "api_key_id": "api_key_id",
        "ip_address": "ip_address",
        "user_agent": "user_agent",
        "type": "api_actor"
      },
      "decision": "blocked",
      "id": "id",
      "abuse_session_id": "abuse_session_id",
      "created_at": "2019-12-27T18:11:19.117Z",
      "organization_id": "organization_id",
      "organization_uuid": "organization_uuid",
      "type": "abuse_decision_received"
    }
  ],
  "first_id": "first_id",
  "has_more": true,
  "last_id": "last_id"
}
```

## Domain types

### Activity List Response

- `ActivityListResponse = AbuseDecisionReceived or AccountDeleted or AccountMigrationCompleted or 711 more`

  - `AbuseDecisionReceived object`

    An external anti-abuse service reported a consequential decision about a sign-in or sign-up attempt.

    - `type: optional "abuse_decision_received"`

      default: abuse_decision_received

    - `actor: APIActor or UserActor or UnauthenticatedUserActor or 9 more`

      - `APIActor object`

        - `type: optional "api_actor"`

          default: api_actor

        - `api_key_id: string`

        - `ip_address: string`

        - `user_agent: string`

      - `UserActor object`

        - `type: optional "user_actor"`

          default: user_actor

        - `email_address: string`

          format: email

        - `ip_address: string`

        - `user_agent: string`

        - `user_id: string`

      - `UnauthenticatedUserActor object`

        - `type: optional "unauthenticated_user_actor"`

          default: unauthenticated_user_actor

        - `ip_address: string`

        - `user_agent: string`

        - `unauthenticated_email_address: optional string or null`

          format: email

      - `AnthropicActor object`

        - `type: optional "anthropic_actor"`

          default: anthropic_actor

        - `email_address: optional string or null`

          format: email

      - `SystemActor object`

        Automated background processing performed by Anthropic systems, acting
        without a user or customer credential.

        - `type: optional "system_actor"`

          default: system_actor

        - `service: optional string or null`

          Name of the automated process that performed the action, when known.

      - `AgentActor object`

        An agent acting under its own identity rather than a user's.

        - `type: optional "agent_actor"`

          default: agent_actor

        - `agent_id: string`

          The agent's ID, such as "cagt_01HX...".

      - `AdminAPIKeyActor object`

        - `type: optional "admin_api_key_actor"`

          default: admin_api_key_actor

        - `admin_api_key_id: string`

        - `ip_address: string`

        - `user_agent: string`

      - `ServiceAccountActor object`

        - `type: optional "service_account_actor"`

          default: service_account_actor

        - `ip_address: string`

        - `service_account_id: string`

        - `user_agent: string`

      - `ScimDirectorySyncActor object`

        - `type: optional "scim_directory_sync_actor"`

          default: scim_directory_sync_actor

        - `directory_id: string`

        - `workos_event_id: string`

        - `idp_connection_type: optional string or null`

      - `FederatedIdentityActor object`

        A federated external workload authenticated via a verified OIDC token.

        Carries the verified issuer, subject, and audience claims from the
        presented JWT.

        - `type: optional "federated_identity_actor"`

          default: federated_identity_actor

        - `issuer: string`

        - `subject: string`

        - `audience: optional array of string`

        - `ip_address: optional string or null`

        - `user_agent: optional string or null`

      - `FederatedActor object`

        An external identity asserted by a trusted provider — a cloud-provider
        gateway or a customer-registered federation issuer — acting without an
        Anthropic-provisioned account or service account.

        - `type: optional "federated_actor"`

          default: federated_actor

        - `provider: Aws or Azure or Gcp or Oidc`

          - `Aws object`

            Asserting party: the AWS account the organization is bound to.

            - `type: optional "aws"`

              default: aws

            - `account_id: string`

            - `signed_principal: string`

              The AWS-signed ARN of the IAM principal that requested the token.

          - `Azure object`

            Asserting party: the Azure subscription the organization is bound to.

            - `type: optional "azure"`

              default: azure

            - `subscription_id: string`

          - `Gcp object`

            Asserting party: the GCP project the organization is bound to.

            - `type: optional "gcp"`

              default: gcp

            - `project_number: string`

          - `Oidc object`

            Asserting party: a customer-registered OIDC federation issuer.

            - `type: optional "oidc"`

              default: oidc

            - `issuer: optional string or null`

              The federation issuer's URL. Null when the presented credential failed verification.

        - `ip_address: optional string or null`

        - `subject: optional string or null`

          The provider's verified identifier for the caller; its form depends on the provider.

        - `user_agent: optional string or null`

      - `AttestedDeviceActor object`

        An attested mobile device authenticated via Apple App Attest.

        - `type: optional "attested_device_actor"`

          default: attested_device_actor

        - `external_client_id: string`

        - `kid_hash: string`

        - `ip_address: optional string or null`

        - `user_agent: optional string or null`

    - `decision: "blocked" or "unspecified"`

      The decision applied to the session.

      - `"blocked"`

      - `"unspecified"`

    - `id: optional string`

      Unique identifier for the activity e.g. 'activity_abcd1234'

    - `abuse_session_id: optional string or null`

      The anti-abuse service's opaque session identifier for correlation.

    - `created_at: optional string`

      When this activity occurred.

      format: date-time

    - `organization_id: optional string or null`

      Organization ID this activity is associated with

    - `organization_uuid: optional string or null`

      Organization UUID where the activity occurred. Null when the activity is not tied to an organization (for example, login and logout events or calls to the Compliance API).

  - `AccountDeleted object`

    User-initiated self-service account deletion.

    - `type: optional "account_deleted"`

      default: account_deleted

    - `actor: APIActor or UserActor or UnauthenticatedUserActor or 9 more`

      - `APIActor object`

        - `type: optional "api_actor"`

          default: api_actor

        - `api_key_id: string`

        - `ip_address: string`

        - `user_agent: string`

      - `UserActor object`

        - `type: optional "user_actor"`

          default: user_actor

        - `email_address: string`

          format: email

        - `ip_address: string`

        - `user_agent: string`

        - `user_id: string`

      - `UnauthenticatedUserActor object`

        - `type: optional "unauthenticated_user_actor"`

          default: unauthenticated_user_actor

        - `ip_address: string`

        - `user_agent: string`

        - `unauthenticated_email_address: optional string or null`

          format: email

      - `AnthropicActor object`

        - `type: optional "anthropic_actor"`

          default: anthropic_actor

        - `email_address: optional string or null`

          format: email

      - `SystemActor object`

        Automated background processing performed by Anthropic systems, acting
        without a user or customer credential.

        - `type: optional "system_actor"`

          default: system_actor

        - `service: optional string or null`

          Name of the automated process that performed the action, when known.

      - `AgentActor object`

        An agent acting under its own identity rather than a user's.

        - `type: optional "agent_actor"`

          default: agent_actor

        - `agent_id: string`

          The agent's ID, such as "cagt_01HX...".

      - `AdminAPIKeyActor object`

        - `type: optional "admin_api_key_actor"`

          default: admin_api_key_actor

        - `admin_api_key_id: string`

        - `ip_address: string`

        - `user_agent: string`

      - `ServiceAccountActor object`

        - `type: optional "service_account_actor"`

          default: service_account_actor

        - `ip_address: string`

        - `service_account_id: string`

        - `user_agent: string`

      - `ScimDirectorySyncActor object`

        - `type: optional "scim_directory_sync_actor"`

          default: scim_directory_sync_actor

        - `directory_id: string`

        - `workos_event_id: string`

        - `idp_connection_type: optional string or null`

      - `FederatedIdentityActor object`

        A federated external workload authenticated via a verified OIDC token.

        Carries the verified issuer, subject, and audience claims from the
        presented JWT.

        - `type: optional "federated_identity_actor"`

          default: federated_identity_actor

        - `issuer: string`

        - `subject: string`

        - `audience: optional array of string`

        - `ip_address: optional string or null`

        - `user_agent: optional string or null`

      - `FederatedActor object`

        An external identity asserted by a trusted provider — a cloud-provider
        gateway or a customer-registered federation issuer — acting without an
        Anthropic-provisioned account or service account.

        - `type: optional "federated_actor"`

          default: federated_actor

        - `provider: Aws or Azure or Gcp or Oidc`

          - `Aws object`

            Asserting party: the AWS account the organization is bound to.

            - `type: optional "aws"`

              default: aws

            - `account_id: string`

            - `signed_principal: string`

              The AWS-signed ARN of the IAM principal that requested the token.

          - `Azure object`

            Asserting party: the Azure subscription the organization is bound to.

            - `type: optional "azure"`

              default: azure

            - `subscription_id: string`

          - `Gcp object`

            Asserting party: the GCP project the organization is bound to.

            - `type: optional "gcp"`

              default: gcp

            - `project_number: string`

          - `Oidc object`

            Asserting party: a customer-registered OIDC federation issuer.

            - `type: optional "oidc"`

              default: oidc

            - `issuer: optional string or null`

              The federation issuer's URL. Null when the presented credential failed verification.

        - `ip_address: optional string or null`

        - `subject: optional string or null`

          The provider's verified identifier for the caller; its form depends on the provider.

        - `user_agent: optional string or null`

      - `AttestedDeviceActor object`

        An attested mobile device authenticated via Apple App Attest.

        - `type: optional "attested_device_actor"`

          default: attested_device_actor

        - `external_client_id: string`

        - `kid_hash: string`

        - `ip_address: optional string or null`

        - `user_agent: optional string or null`

    - `id: optional string`

      Unique identifier for the activity e.g. 'activity_abcd1234'

    - `created_at: optional string`

      When this activity occurred.

      format: date-time

    - `organization_id: optional string or null`

      Organization ID this activity is associated with

    - `organization_uuid: optional string or null`

      Organization UUID where the activity occurred. Null when the activity is not tied to an organization (for example, login and logout events or calls to the Compliance API).

  - `AccountMigrationCompleted object`

    A personal Claude account's migration into the organization finished: the migrated data is now part of the organization.

    - `type: optional "account_migration_completed"`

      default: account_migration_completed

    - `account_migration_id: string`

      Tagged ID of the migration, e.g. "amig_...", matching the account_migration_started activity that opened it.

    - `actor: APIActor or UserActor or UnauthenticatedUserActor or 9 more`

      - `APIActor object`

        - `type: optional "api_actor"`

          default: api_actor

        - `api_key_id: string`

        - `ip_address: string`

        - `user_agent: string`

      - `UserActor object`

        - `type: optional "user_actor"`

          default: user_actor

        - `email_address: string`

          format: email

        - `ip_address: string`

        - `user_agent: string`

        - `user_id: string`

      - `UnauthenticatedUserActor object`

        - `type: optional "unauthenticated_user_actor"`

          default: unauthenticated_user_actor

        - `ip_address: string`

        - `user_agent: string`

        - `unauthenticated_email_address: optional string or null`

          format: email

      - `AnthropicActor object`

        - `type: optional "anthropic_actor"`

          default: anthropic_actor

        - `email_address: optional string or null`

          format: email

      - `SystemActor object`

        Automated background processing performed by Anthropic systems, acting
        without a user or customer credential.

        - `type: optional "system_actor"`

          default: system_actor

        - `service: optional string or null`

          Name of the automated process that performed the action, when known.

      - `AgentActor object`

        An agent acting under its own identity rather than a user's.

        - `type: optional "agent_actor"`

          default: agent_actor

        - `agent_id: string`

          The agent's ID, such as "cagt_01HX...".

      - `AdminAPIKeyActor object`

        - `type: optional "admin_api_key_actor"`

          default: admin_api_key_actor

        - `admin_api_key_id: string`

        - `ip_address: string`

        - `user_agent: string`

      - `ServiceAccountActor object`

        - `type: optional "service_account_actor"`

          default: service_account_actor

        - `ip_address: string`

        - `service_account_id: string`

        - `user_agent: string`

      - `ScimDirectorySyncActor object`

        - `type: optional "scim_directory_sync_actor"`

          default: scim_directory_sync_actor

        - `directory_id: string`

        - `workos_event_id: string`

        - `idp_connection_type: optional string or null`

      - `FederatedIdentityActor object`

        A federated external workload authenticated via a verified OIDC token.

        Carries the verified issuer, subject, and audience claims from the
        presented JWT.

        - `type: optional "federated_identity_actor"`

          default: federated_identity_actor

        - `issuer: string`

        - `subject: string`

        - `audience: optional array of string`

        - `ip_address: optional string or null`

        - `user_agent: optional string or null`

      - `FederatedActor object`

        An external identity asserted by a trusted provider — a cloud-provider
        gateway or a customer-registered federation issuer — acting without an
        Anthropic-provisioned account or service account.

        - `type: optional "federated_actor"`

          default: federated_actor

        - `provider: Aws or Azure or Gcp or Oidc`

          - `Aws object`

            Asserting party: the AWS account the organization is bound to.

            - `type: optional "aws"`

              default: aws

            - `account_id: string`

            - `signed_principal: string`

              The AWS-signed ARN of the IAM principal that requested the token.

          - `Azure object`

            Asserting party: the Azure subscription the organization is bound to.

            - `type: optional "azure"`

              default: azure

            - `subscription_id: string`

          - `Gcp object`

            Asserting party: the GCP project the organization is bound to.

            - `type: optional "gcp"`

              default: gcp

            - `project_number: string`

          - `Oidc object`

            Asserting party: a customer-registered OIDC federation issuer.

            - `type: optional "oidc"`

              default: oidc

            - `issuer: optional string or null`

              The federation issuer's URL. Null when the presented credential failed verification.

        - `ip_address: optional string or null`

        - `subject: optional string or null`

          The provider's verified identifier for the caller; its form depends on the provider.

        - `user_agent: optional string or null`

      - `AttestedDeviceActor object`

        An attested mobile device authenticated via Apple App Attest.

        - `type: optional "attested_device_actor"`

          default: attested_device_actor

        - `external_client_id: string`

        - `kid_hash: string`

        - `ip_address: optional string or null`

        - `user_agent: optional string or null`

    - `id: optional string`

      Unique identifier for the activity e.g. 'activity_abcd1234'

    - `created_at: optional string`

      When this activity occurred.

      format: date-time

    - `migrated_user_email: optional string or null`

      Email address of the user whose personal account was migrated, when known.

    - `migrated_user_id: optional string or null`

      Tagged ID of the user whose personal account was migrated, e.g. "user_...", when known.

    - `organization_id: optional string or null`

      Organization ID this activity is associated with

    - `organization_uuid: optional string or null`

      Organization UUID where the activity occurred. Null when the activity is not tied to an organization (for example, login and logout events or calls to the Compliance API).

  - `AccountMigrationFailed object`

    A personal Claude account's migration into the organization did not complete.

    - `type: optional "account_migration_failed"`

      default: account_migration_failed

    - `account_migration_id: string`

      Tagged ID of the migration, e.g. "amig_...", matching the account_migration_started activity that opened it, if one was recorded; a later retry is a new migration with its own ID.

    - `actor: APIActor or UserActor or UnauthenticatedUserActor or 9 more`

      - `APIActor object`

        - `type: optional "api_actor"`

          default: api_actor

        - `api_key_id: string`

        - `ip_address: string`

        - `user_agent: string`

      - `UserActor object`

        - `type: optional "user_actor"`

          default: user_actor

        - `email_address: string`

          format: email

        - `ip_address: string`

        - `user_agent: string`

        - `user_id: string`

      - `UnauthenticatedUserActor object`

        - `type: optional "unauthenticated_user_actor"`

          default: unauthenticated_user_actor

        - `ip_address: string`

        - `user_agent: string`

        - `unauthenticated_email_address: optional string or null`

          format: email

      - `AnthropicActor object`

        - `type: optional "anthropic_actor"`

          default: anthropic_actor

        - `email_address: optional string or null`

          format: email

      - `SystemActor object`

        Automated background processing performed by Anthropic systems, acting
        without a user or customer credential.

        - `type: optional "system_actor"`

          default: system_actor

        - `service: optional string or null`

          Name of the automated process that performed the action, when known.

      - `AgentActor object`

        An agent acting under its own identity rather than a user's.

        - `type: optional "agent_actor"`

          default: agent_actor

        - `agent_id: string`

          The agent's ID, such as "cagt_01HX...".

      - `AdminAPIKeyActor object`

        - `type: optional "admin_api_key_actor"`

          default: admin_api_key_actor

        - `admin_api_key_id: string`

        - `ip_address: string`

        - `user_agent: string`

      - `ServiceAccountActor object`

        - `type: optional "service_account_actor"`

          default: service_account_actor

        - `ip_address: string`

        - `service_account_id: string`

        - `user_agent: string`

      - `ScimDirectorySyncActor object`

        - `type: optional "scim_directory_sync_actor"`

          default: scim_directory_sync_actor

        - `directory_id: string`

        - `workos_event_id: string`

        - `idp_connection_type: optional string or null`

      - `FederatedIdentityActor object`

        A federated external workload authenticated via a verified OIDC token.

        Carries the verified issuer, subject, and audience claims from the
        presented JWT.

        - `type: optional "federated_identity_actor"`

          default: federated_identity_actor

        - `issuer: string`

        - `subject: string`

        - `audience: optional array of string`

        - `ip_address: optional string or null`

        - `user_agent: optional string or null`

      - `FederatedActor object`

        An external identity asserted by a trusted provider — a cloud-provider
        gateway or a customer-registered federation issuer — acting without an
        Anthropic-provisioned account or service account.

        - `type: optional "federated_actor"`

          default: federated_actor

        - `provider: Aws or Azure or Gcp or Oidc`

          - `Aws object`

            Asserting party: the AWS account the organization is bound to.

            - `type: optional "aws"`

              default: aws

            - `account_id: string`

            - `signed_principal: string`

              The AWS-signed ARN of the IAM principal that requested the token.

          - `Azure object`

            Asserting party: the Azure subscription the organization is bound to.

            - `type: optional "azure"`

              default: azure

            - `subscription_id: string`

          - `Gcp object`

            Asserting party: the GCP project the organization is bound to.

            - `type: optional "gcp"`

              default: gcp

            - `project_number: string`

          - `Oidc object`

            Asserting party: a customer-registered OIDC federation issuer.

            - `type: optional "oidc"`

              default: oidc

            - `issuer: optional string or null`

              The federation issuer's URL. Null when the presented credential failed verification.

        - `ip_address: optional string or null`

        - `subject: optional string or null`

          The provider's verified identifier for the caller; its form depends on the provider.

        - `user_agent: optional string or null`

      - `AttestedDeviceActor object`

        An attested mobile device authenticated via Apple App Attest.

        - `type: optional "attested_device_actor"`

          default: attested_device_actor

        - `external_client_id: string`

        - `kid_hash: string`

        - `ip_address: optional string or null`

        - `user_agent: optional string or null`

    - `id: optional string`

      Unique identifier for the activity e.g. 'activity_abcd1234'

    - `created_at: optional string`

      When this activity occurred.

      format: date-time

    - `failure_reasons: optional array of "already_member_of_target" or "already_migrating" or "anthropic_staff_action" or 12 more`

      Why the migration did not complete, each reason listed once. In these values "source" is the member's personal account and "target" is this organization. "source_equals_target", "source_not_personal_org", "user_not_member_of_source" and "user_not_sole_member_of_source": the account is not a single-member personal account that can be migrated. "target_not_enterprise_org": this organization's plan does not accept the migration. "already_member_of_target": the migration already happened. "target_membership_not_provisioned" and "target_membership_unassigned_no_seats": the member has no usable seat in this organization. "already_migrating": another migration of the same account is in progress. "source_too_large": the personal account holds more data than a migration can move. "target_became_inactive": this organization became inactive before the migration finished. "migration_failed": an error stopped the migration. "anthropic_staff_action": Anthropic staff stopped the migration. "migration_blocked_redacted": stands in for every reason that is not shared with the organization. Values may be added over time; treat an unrecognized value as a generic failure. "unspecified" is never emitted.

      - `"already_member_of_target"`

      - `"already_migrating"`

      - `"anthropic_staff_action"`

      - `"migration_blocked_redacted"`

      - `"migration_failed"`

      - `"source_equals_target"`

      - `"source_not_personal_org"`

      - `"source_too_large"`

      - `"target_became_inactive"`

      - `"target_membership_not_provisioned"`

      - `"target_membership_unassigned_no_seats"`

      - `"target_not_enterprise_org"`

      - `"unspecified"`

      - `"user_not_member_of_source"`

      - `"user_not_sole_member_of_source"`

    - `migrated_user_email: optional string or null`

      Email address of the user whose personal account was being migrated, when known.

    - `migrated_user_id: optional string or null`

      Tagged ID of the user whose personal account was being migrated, e.g. "user_...", when known.

    - `organization_id: optional string or null`

      Organization ID this activity is associated with

    - `organization_uuid: optional string or null`

      Organization UUID where the activity occurred. Null when the activity is not tied to an organization (for example, login and logout events or calls to the Compliance API).

  - `AccountMigrationStarted object`

    A personal Claude account began migrating into the organization: its data, including conversations, projects and files, is being moved from the member's personal account into this organization.

    - `type: optional "account_migration_started"`

      default: account_migration_started

    - `account_migration_id: string`

      Tagged ID of the migration, e.g. "amig_...". The same ID appears on the completed or failed activity that closes the migration, when one is recorded.

    - `actor: APIActor or UserActor or UnauthenticatedUserActor or 9 more`

      - `APIActor object`

        - `type: optional "api_actor"`

          default: api_actor

        - `api_key_id: string`

        - `ip_address: string`

        - `user_agent: string`

      - `UserActor object`

        - `type: optional "user_actor"`

          default: user_actor

        - `email_address: string`

          format: email

        - `ip_address: string`

        - `user_agent: string`

        - `user_id: string`

      - `UnauthenticatedUserActor object`

        - `type: optional "unauthenticated_user_actor"`

          default: unauthenticated_user_actor

        - `ip_address: string`

        - `user_agent: string`

        - `unauthenticated_email_address: optional string or null`

          format: email

      - `AnthropicActor object`

        - `type: optional "anthropic_actor"`

          default: anthropic_actor

        - `email_address: optional string or null`

          format: email

      - `SystemActor object`

        Automated background processing performed by Anthropic systems, acting
        without a user or customer credential.

        - `type: optional "system_actor"`

          default: system_actor

        - `service: optional string or null`

          Name of the automated process that performed the action, when known.

      - `AgentActor object`

        An agent acting under its own identity rather than a user's.

        - `type: optional "agent_actor"`

          default: agent_actor

        - `agent_id: string`

          The agent's ID, such as "cagt_01HX...".

      - `AdminAPIKeyActor object`

        - `type: optional "admin_api_key_actor"`

          default: admin_api_key_actor

        - `admin_api_key_id: string`

        - `ip_address: string`

        - `user_agent: string`

      - `ServiceAccountActor object`

        - `type: optional "service_account_actor"`

          default: service_account_actor

        - `ip_address: string`

        - `service_account_id: string`

        - `user_agent: string`

      - `ScimDirectorySyncActor object`

        - `type: optional "scim_directory_sync_actor"`

          default: scim_directory_sync_actor

        - `directory_id: string`

        - `workos_event_id: string`

        - `idp_connection_type: optional string or null`

      - `FederatedIdentityActor object`

        A federated external workload authenticated via a verified OIDC token.

        Carries the verified issuer, subject, and audience claims from the
        presented JWT.

        - `type: optional "federated_identity_actor"`

          default: federated_identity_actor

        - `issuer: string`

        - `subject: string`

        - `audience: optional array of string`

        - `ip_address: optional string or null`

        - `user_agent: optional string or null`

      - `FederatedActor object`

        An external identity asserted by a trusted provider — a cloud-provider
        gateway or a customer-registered federation issuer — acting without an
        Anthropic-provisioned account or service account.

        - `type: optional "federated_actor"`

          default: federated_actor

        - `provider: Aws or Azure or Gcp or Oidc`

          - `Aws object`

            Asserting party: the AWS account the organization is bound to.

            - `type: optional "aws"`

              default: aws

            - `account_id: string`

            - `signed_principal: string`

              The AWS-signed ARN of the IAM principal that requested the token.

          - `Azure object`

            Asserting party: the Azure subscription the organization is bound to.

            - `type: optional "azure"`

              default: azure

            - `subscription_id: string`

          - `Gcp object`

            Asserting party: the GCP project the organization is bound to.

            - `type: optional "gcp"`

              default: gcp

            - `project_number: string`

          - `Oidc object`

            Asserting party: a customer-registered OIDC federation issuer.

            - `type: optional "oidc"`

              default: oidc

            - `issuer: optional string or null`

              The federation issuer's URL. Null when the presented credential failed verification.

        - `ip_address: optional string or null`

        - `subject: optional string or null`

          The provider's verified identifier for the caller; its form depends on the provider.

        - `user_agent: optional string or null`

      - `AttestedDeviceActor object`

        An attested mobile device authenticated via Apple App Attest.

        - `type: optional "attested_device_actor"`

          default: attested_device_actor

        - `external_client_id: string`

        - `kid_hash: string`

        - `ip_address: optional string or null`

        - `user_agent: optional string or null`

    - `migrated_user_email: string`

      Email address of the user whose personal account is being migrated.

    - `migrated_user_id: string`

      Tagged ID of the user whose personal account is being migrated, e.g. "user_...".

    - `id: optional string`

      Unique identifier for the activity e.g. 'activity_abcd1234'

    - `created_at: optional string`

      When this activity occurred.

      format: date-time

    - `organization_id: optional string or null`

      Organization ID this activity is associated with

    - `organization_uuid: optional string or null`

      Organization UUID where the activity occurred. Null when the activity is not tied to an organization (for example, login and logout events or calls to the Compliance API).

  - `AdminAPIKeyCreated object`

    An admin API key was created.

    - `type: optional "admin_api_key_created"`

      default: admin_api_key_created

    - `actor: APIActor or UserActor or UnauthenticatedUserActor or 9 more`

      - `APIActor object`

        - `type: optional "api_actor"`

          default: api_actor

        - `api_key_id: string`

        - `ip_address: string`

        - `user_agent: string`

      - `UserActor object`

        - `type: optional "user_actor"`

          default: user_actor

        - `email_address: string`

          format: email

        - `ip_address: string`

        - `user_agent: string`

        - `user_id: string`

      - `UnauthenticatedUserActor object`

        - `type: optional "unauthenticated_user_actor"`

          default: unauthenticated_user_actor

        - `ip_address: string`

        - `user_agent: string`

        - `unauthenticated_email_address: optional string or null`

          format: email

      - `AnthropicActor object`

        - `type: optional "anthropic_actor"`

          default: anthropic_actor

        - `email_address: optional string or null`

          format: email

      - `SystemActor object`

        Automated background processing performed by Anthropic systems, acting
        without a user or customer credential.

        - `type: optional "system_actor"`

          default: system_actor

        - `service: optional string or null`

          Name of the automated process that performed the action, when known.

      - `AgentActor object`

        An agent acting under its own identity rather than a user's.

        - `type: optional "agent_actor"`

          default: agent_actor

        - `agent_id: string`

          The agent's ID, such as "cagt_01HX...".

      - `AdminAPIKeyActor object`

        - `type: optional "admin_api_key_actor"`

          default: admin_api_key_actor

        - `admin_api_key_id: string`

        - `ip_address: string`

        - `user_agent: string`

      - `ServiceAccountActor object`

        - `type: optional "service_account_actor"`

          default: service_account_actor

        - `ip_address: string`

        - `service_account_id: string`

        - `user_agent: string`

      - `ScimDirectorySyncActor object`

        - `type: optional "scim_directory_sync_actor"`

          default: scim_directory_sync_actor

        - `directory_id: string`

        - `workos_event_id: string`

        - `idp_connection_type: optional string or null`

      - `FederatedIdentityActor object`

        A federated external workload authenticated via a verified OIDC token.

        Carries the verified issuer, subject, and audience claims from the
        presented JWT.

        - `type: optional "federated_identity_actor"`

          default: federated_identity_actor

        - `issuer: string`

        - `subject: string`

        - `audience: optional array of string`

        - `ip_address: optional string or null`

        - `user_agent: optional string or null`

      - `FederatedActor object`

        An external identity asserted by a trusted provider — a cloud-provider
        gateway or a customer-registered federation issuer — acting without an
        Anthropic-provisioned account or service account.

        - `type: optional "federated_actor"`

          default: federated_actor

        - `provider: Aws or Azure or Gcp or Oidc`

          - `Aws object`

            Asserting party: the AWS account the organization is bound to.

            - `type: optional "aws"`

              default: aws

            - `account_id: string`

            - `signed_principal: string`

              The AWS-signed ARN of the IAM principal that requested the token.

          - `Azure object`

            Asserting party: the Azure subscription the organization is bound to.

            - `type: optional "azure"`

              default: azure

            - `subscription_id: string`

          - `Gcp object`

            Asserting party: the GCP project the organization is bound to.

            - `type: optional "gcp"`

              default: gcp

            - `project_number: string`

          - `Oidc object`

            Asserting party: a customer-registered OIDC federation issuer.

            - `type: optional "oidc"`

              default: oidc

            - `issuer: optional string or null`

              The federation issuer's URL. Null when the presented credential failed verification.

        - `ip_address: optional string or null`

        - `subject: optional string or null`

          The provider's verified identifier for the caller; its form depends on the provider.

        - `user_agent: optional string or null`

      - `AttestedDeviceActor object`

        An attested mobile device authenticated via Apple App Attest.

        - `type: optional "attested_device_actor"`

          default: attested_device_actor

        - `external_client_id: string`

        - `kid_hash: string`

        - `ip_address: optional string or null`

        - `user_agent: optional string or null`

    - `admin_api_key_id: string`

      Tagged ID of the created admin API key

    - `id: optional string`

      Unique identifier for the activity e.g. 'activity_abcd1234'

    - `created_at: optional string`

      When this activity occurred.

      format: date-time

    - `organization_id: optional string or null`

      Organization ID this activity is associated with

    - `organization_uuid: optional string or null`

      Organization UUID where the activity occurred. Null when the activity is not tied to an organization (for example, login and logout events or calls to the Compliance API).

    - `scopes: optional array of string`

      Scopes granted to the key (empty for legacy non-scoped admin keys)

  - `AdminAPIKeyDeleted object`

    An admin API key was deleted.

    - `type: optional "admin_api_key_deleted"`

      default: admin_api_key_deleted

    - `actor: APIActor or UserActor or UnauthenticatedUserActor or 9 more`

      - `APIActor object`

        - `type: optional "api_actor"`

          default: api_actor

        - `api_key_id: string`

        - `ip_address: string`

        - `user_agent: string`

      - `UserActor object`

        - `type: optional "user_actor"`

          default: user_actor

        - `email_address: string`

          format: email

        - `ip_address: string`

        - `user_agent: string`

        - `user_id: string`

      - `UnauthenticatedUserActor object`

        - `type: optional "unauthenticated_user_actor"`

          default: unauthenticated_user_actor

        - `ip_address: string`

        - `user_agent: string`

        - `unauthenticated_email_address: optional string or null`

          format: email

      - `AnthropicActor object`

        - `type: optional "anthropic_actor"`

          default: anthropic_actor

        - `email_address: optional string or null`

          format: email

      - `SystemActor object`

        Automated background processing performed by Anthropic systems, acting
        without a user or customer credential.

        - `type: optional "system_actor"`

          default: system_actor

        - `service: optional string or null`

          Name of the automated process that performed the action, when known.

      - `AgentActor object`

        An agent acting under its own identity rather than a user's.

        - `type: optional "agent_actor"`

          default: agent_actor

        - `agent_id: string`

          The agent's ID, such as "cagt_01HX...".

      - `AdminAPIKeyActor object`

        - `type: optional "admin_api_key_actor"`

          default: admin_api_key_actor

        - `admin_api_key_id: string`

        - `ip_address: string`

        - `user_agent: string`

      - `ServiceAccountActor object`

        - `type: optional "service_account_actor"`

          default: service_account_actor

        - `ip_address: string`

        - `service_account_id: string`

        - `user_agent: string`

      - `ScimDirectorySyncActor object`

        - `type: optional "scim_directory_sync_actor"`

          default: scim_directory_sync_actor

        - `directory_id: string`

        - `workos_event_id: string`

        - `idp_connection_type: optional string or null`

      - `FederatedIdentityActor object`

        A federated external workload authenticated via a verified OIDC token.

        Carries the verified issuer, subject, and audience claims from the
        presented JWT.

        - `type: optional "federated_identity_actor"`

          default: federated_identity_actor

        - `issuer: string`

        - `subject: string`

        - `audience: optional array of string`

        - `ip_address: optional string or null`

        - `user_agent: optional string or null`

      - `FederatedActor object`

        An external identity asserted by a trusted provider — a cloud-provider
        gateway or a customer-registered federation issuer — acting without an
        Anthropic-provisioned account or service account.

        - `type: optional "federated_actor"`

          default: federated_actor

        - `provider: Aws or Azure or Gcp or Oidc`

          - `Aws object`

            Asserting party: the AWS account the organization is bound to.

            - `type: optional "aws"`

              default: aws

            - `account_id: string`

            - `signed_principal: string`

              The AWS-signed ARN of the IAM principal that requested the token.

          - `Azure object`

            Asserting party: the Azure subscription the organization is bound to.

            - `type: optional "azure"`

              default: azure

            - `subscription_id: string`

          - `Gcp object`

            Asserting party: the GCP project the organization is bound to.

            - `type: optional "gcp"`

              default: gcp

            - `project_number: string`

          - `Oidc object`

            Asserting party: a customer-registered OIDC federation issuer.

            - `type: optional "oidc"`

              default: oidc

            - `issuer: optional string or null`

              The federation issuer's URL. Null when the presented credential failed verification.

        - `ip_address: optional string or null`

        - `subject: optional string or null`

          The provider's verified identifier for the caller; its form depends on the provider.

        - `user_agent: optional string or null`

      - `AttestedDeviceActor object`

        An attested mobile device authenticated via Apple App Attest.

        - `type: optional "attested_device_actor"`

          default: attested_device_actor

        - `external_client_id: string`

        - `kid_hash: string`

        - `ip_address: optional string or null`

        - `user_agent: optional string or null`

    - `admin_api_key_id: string`

      Tagged ID of the deleted admin API key

    - `id: optional string`

      Unique identifier for the activity e.g. 'activity_abcd1234'

    - `created_at: optional string`

      When this activity occurred.

      format: date-time

    - `organization_id: optional string or null`

      Organization ID this activity is associated with

    - `organization_uuid: optional string or null`

      Organization UUID where the activity occurred. Null when the activity is not tied to an organization (for example, login and logout events or calls to the Compliance API).

  - `AdminAPIKeyUpdated object`

    An admin API key was updated (renamed or activated/deactivated).

    - `type: optional "admin_api_key_updated"`

      default: admin_api_key_updated

    - `actor: APIActor or UserActor or UnauthenticatedUserActor or 9 more`

      - `APIActor object`

        - `type: optional "api_actor"`

          default: api_actor

        - `api_key_id: string`

        - `ip_address: string`

        - `user_agent: string`

      - `UserActor object`

        - `type: optional "user_actor"`

          default: user_actor

        - `email_address: string`

          format: email

        - `ip_address: string`

        - `user_agent: string`

        - `user_id: string`

      - `UnauthenticatedUserActor object`

        - `type: optional "unauthenticated_user_actor"`

          default: unauthenticated_user_actor

        - `ip_address: string`

        - `user_agent: string`

        - `unauthenticated_email_address: optional string or null`

          format: email

      - `AnthropicActor object`

        - `type: optional "anthropic_actor"`

          default: anthropic_actor

        - `email_address: optional string or null`

          format: email

      - `SystemActor object`

        Automated background processing performed by Anthropic systems, acting
        without a user or customer credential.

        - `type: optional "system_actor"`

          default: system_actor

        - `service: optional string or null`

          Name of the automated process that performed the action, when known.

      - `AgentActor object`

        An agent acting under its own identity rather than a user's.

        - `type: optional "agent_actor"`

          default: agent_actor

        - `agent_id: string`

          The agent's ID, such as "cagt_01HX...".

      - `AdminAPIKeyActor object`

        - `type: optional "admin_api_key_actor"`

          default: admin_api_key_actor

        - `admin_api_key_id: string`

        - `ip_address: string`

        - `user_agent: string`

      - `ServiceAccountActor object`

        - `type: optional "service_account_actor"`

          default: service_account_actor

        - `ip_address: string`

        - `service_account_id: string`

        - `user_agent: string`

      - `ScimDirectorySyncActor object`

        - `type: optional "scim_directory_sync_actor"`

          default: scim_directory_sync_actor

        - `directory_id: string`

        - `workos_event_id: string`

        - `idp_connection_type: optional string or null`

      - `FederatedIdentityActor object`

        A federated external workload authenticated via a verified OIDC token.

        Carries the verified issuer, subject, and audience claims from the
        presented JWT.

        - `type: optional "federated_identity_actor"`

          default: federated_identity_actor

        - `issuer: string`

        - `subject: string`

        - `audience: optional array of string`

        - `ip_address: optional string or null`

        - `user_agent: optional string or null`

      - `FederatedActor object`

        An external identity asserted by a trusted provider — a cloud-provider
        gateway or a customer-registered federation issuer — acting without an
        Anthropic-provisioned account or service account.

        - `type: optional "federated_actor"`

          default: federated_actor

        - `provider: Aws or Azure or Gcp or Oidc`

          - `Aws object`

            Asserting party: the AWS account the organization is bound to.

            - `type: optional "aws"`

              default: aws

            - `account_id: string`

            - `signed_principal: string`

              The AWS-signed ARN of the IAM principal that requested the token.

          - `Azure object`

            Asserting party: the Azure subscription the organization is bound to.

            - `type: optional "azure"`

              default: azure

            - `subscription_id: string`

          - `Gcp object`

            Asserting party: the GCP project the organization is bound to.

            - `type: optional "gcp"`

              default: gcp

            - `project_number: string`

          - `Oidc object`

            Asserting party: a customer-registered OIDC federation issuer.

            - `type: optional "oidc"`

              default: oidc

            - `issuer: optional string or null`

              The federation issuer's URL. Null when the presented credential failed verification.

        - `ip_address: optional string or null`

        - `subject: optional string or null`

          The provider's verified identifier for the caller; its form depends on the provider.

        - `user_agent: optional string or null`

      - `AttestedDeviceActor object`

        An attested mobile device authenticated via Apple App Attest.

        - `type: optional "attested_device_actor"`

          default: attested_device_actor

        - `external_client_id: string`

        - `kid_hash: string`

        - `ip_address: optional string or null`

        - `user_agent: optional string or null`

    - `admin_api_key_id: string`

      Tagged ID of the updated admin API key

    - `id: optional string`

      Unique identifier for the activity e.g. 'activity_abcd1234'

    - `created_at: optional string`

      When this activity occurred.

      format: date-time

    - `organization_id: optional string or null`

      Organization ID this activity is associated with

    - `organization_uuid: optional string or null`

      Organization UUID where the activity occurred. Null when the activity is not tied to an organization (for example, login and logout events or calls to the Compliance API).

    - `updates: optional array of object`

      The field-level changes applied in this update

      - `type: "name" or "status" or "unspecified"`

        The admin API key field that changed

        - `"name"`

        - `"status"`

        - `"unspecified"`

      - `current_value: string`

        Field value immediately after this change

      - `previous_value: string`

        Field value immediately before this change

  - `AdminConnectorRequestResolved object`

    Admin approved or dismissed pending member requests to enable an MCP connector.

    - `type: optional "admin_connector_request_resolved"`

      default: admin_connector_request_resolved

    - `actor: APIActor or UserActor or UnauthenticatedUserActor or 9 more`

      - `APIActor object`

        - `type: optional "api_actor"`

          default: api_actor

        - `api_key_id: string`

        - `ip_address: string`

        - `user_agent: string`

      - `UserActor object`

        - `type: optional "user_actor"`

          default: user_actor

        - `email_address: string`

          format: email

        - `ip_address: string`

        - `user_agent: string`

        - `user_id: string`

      - `UnauthenticatedUserActor object`

        - `type: optional "unauthenticated_user_actor"`

          default: unauthenticated_user_actor

        - `ip_address: string`

        - `user_agent: string`

        - `unauthenticated_email_address: optional string or null`

          format: email

      - `AnthropicActor object`

        - `type: optional "anthropic_actor"`

          default: anthropic_actor

        - `email_address: optional string or null`

          format: email

      - `SystemActor object`

        Automated background processing performed by Anthropic systems, acting
        without a user or customer credential.

        - `type: optional "system_actor"`

          default: system_actor

        - `service: optional string or null`

          Name of the automated process that performed the action, when known.

      - `AgentActor object`

        An agent acting under its own identity rather than a user's.

        - `type: optional "agent_actor"`

          default: agent_actor

        - `agent_id: string`

          The agent's ID, such as "cagt_01HX...".

      - `AdminAPIKeyActor object`

        - `type: optional "admin_api_key_actor"`

          default: admin_api_key_actor

        - `admin_api_key_id: string`

        - `ip_address: string`

        - `user_agent: string`

      - `ServiceAccountActor object`

        - `type: optional "service_account_actor"`

          default: service_account_actor

        - `ip_address: string`

        - `service_account_id: string`

        - `user_agent: string`

      - `ScimDirectorySyncActor object`

        - `type: optional "scim_directory_sync_actor"`

          default: scim_directory_sync_actor

        - `directory_id: string`

        - `workos_event_id: string`

        - `idp_connection_type: optional string or null`

      - `FederatedIdentityActor object`

        A federated external workload authenticated via a verified OIDC token.

        Carries the verified issuer, subject, and audience claims from the
        presented JWT.

        - `type: optional "federated_identity_actor"`

          default: federated_identity_actor

        - `issuer: string`

        - `subject: string`

        - `audience: optional array of string`

        - `ip_address: optional string or null`

        - `user_agent: optional string or null`

      - `FederatedActor object`

        An external identity asserted by a trusted provider — a cloud-provider
        gateway or a customer-registered federation issuer — acting without an
        Anthropic-provisioned account or service account.

        - `type: optional "federated_actor"`

          default: federated_actor

        - `provider: Aws or Azure or Gcp or Oidc`

          - `Aws object`

            Asserting party: the AWS account the organization is bound to.

            - `type: optional "aws"`

              default: aws

            - `account_id: string`

            - `signed_principal: string`

              The AWS-signed ARN of the IAM principal that requested the token.

          - `Azure object`

            Asserting party: the Azure subscription the organization is bound to.

            - `type: optional "azure"`

              default: azure

            - `subscription_id: string`

          - `Gcp object`

            Asserting party: the GCP project the organization is bound to.

            - `type: optional "gcp"`

              default: gcp

            - `project_number: string`

          - `Oidc object`

            Asserting party: a customer-registered OIDC federation issuer.

            - `type: optional "oidc"`

              default: oidc

            - `issuer: optional string or null`

              The federation issuer's URL. Null when the presented credential failed verification.

        - `ip_address: optional string or null`

        - `subject: optional string or null`

          The provider's verified identifier for the caller; its form depends on the provider.

        - `user_agent: optional string or null`

      - `AttestedDeviceActor object`

        An attested mobile device authenticated via Apple App Attest.

        - `type: optional "attested_device_actor"`

          default: attested_device_actor

        - `external_client_id: string`

        - `kid_hash: string`

        - `ip_address: optional string or null`

        - `user_agent: optional string or null`

    - `decision: "approved" or "dismissed" or "unspecified"`

      - `"approved"`

      - `"dismissed"`

      - `"unspecified"`

    - `mcp_server_id: string`

    - `resolved_count: number`

    - `id: optional string`

      Unique identifier for the activity e.g. 'activity_abcd1234'

    - `created_at: optional string`

      When this activity occurred.

      format: date-time

    - `organization_id: optional string or null`

      Organization ID this activity is associated with

    - `organization_uuid: optional string or null`

      Organization UUID where the activity occurred. Null when the activity is not tied to an organization (for example, login and logout events or calls to the Compliance API).

  - `AdminRequestCreated object`

    Admin request created by an org member (seat upgrade, role upgrade, limit increase, join org, end-user invite).

    - `type: optional "admin_request_created"`

      default: admin_request_created

    - `actor: APIActor or UserActor or UnauthenticatedUserActor or 9 more`

      - `APIActor object`

        - `type: optional "api_actor"`

          default: api_actor

        - `api_key_id: string`

        - `ip_address: string`

        - `user_agent: string`

      - `UserActor object`

        - `type: optional "user_actor"`

          default: user_actor

        - `email_address: string`

          format: email

        - `ip_address: string`

        - `user_agent: string`

        - `user_id: string`

      - `UnauthenticatedUserActor object`

        - `type: optional "unauthenticated_user_actor"`

          default: unauthenticated_user_actor

        - `ip_address: string`

        - `user_agent: string`

        - `unauthenticated_email_address: optional string or null`

          format: email

      - `AnthropicActor object`

        - `type: optional "anthropic_actor"`

          default: anthropic_actor

        - `email_address: optional string or null`

          format: email

      - `SystemActor object`

        Automated background processing performed by Anthropic systems, acting
        without a user or customer credential.

        - `type: optional "system_actor"`

          default: system_actor

        - `service: optional string or null`

          Name of the automated process that performed the action, when known.

      - `AgentActor object`

        An agent acting under its own identity rather than a user's.

        - `type: optional "agent_actor"`

          default: agent_actor

        - `agent_id: string`

          The agent's ID, such as "cagt_01HX...".

      - `AdminAPIKeyActor object`

        - `type: optional "admin_api_key_actor"`

          default: admin_api_key_actor

        - `admin_api_key_id: string`

        - `ip_address: string`

        - `user_agent: string`

      - `ServiceAccountActor object`

        - `type: optional "service_account_actor"`

          default: service_account_actor

        - `ip_address: string`

        - `service_account_id: string`

        - `user_agent: string`

      - `ScimDirectorySyncActor object`

        - `type: optional "scim_directory_sync_actor"`

          default: scim_directory_sync_actor

        - `directory_id: string`

        - `workos_event_id: string`

        - `idp_connection_type: optional string or null`

      - `FederatedIdentityActor object`

        A federated external workload authenticated via a verified OIDC token.

        Carries the verified issuer, subject, and audience claims from the
        presented JWT.

        - `type: optional "federated_identity_actor"`

          default: federated_identity_actor

        - `issuer: string`

        - `subject: string`

        - `audience: optional array of string`

        - `ip_address: optional string or null`

        - `user_agent: optional string or null`

      - `FederatedActor object`

        An external identity asserted by a trusted provider — a cloud-provider
        gateway or a customer-registered federation issuer — acting without an
        Anthropic-provisioned account or service account.

        - `type: optional "federated_actor"`

          default: federated_actor

        - `provider: Aws or Azure or Gcp or Oidc`

          - `Aws object`

            Asserting party: the AWS account the organization is bound to.

            - `type: optional "aws"`

              default: aws

            - `account_id: string`

            - `signed_principal: string`

              The AWS-signed ARN of the IAM principal that requested the token.

          - `Azure object`

            Asserting party: the Azure subscription the organization is bound to.

            - `type: optional "azure"`

              default: azure

            - `subscription_id: string`

          - `Gcp object`

            Asserting party: the GCP project the organization is bound to.

            - `type: optional "gcp"`

              default: gcp

            - `project_number: string`

          - `Oidc object`

            Asserting party: a customer-registered OIDC federation issuer.

            - `type: optional "oidc"`

              default: oidc

            - `issuer: optional string or null`

              The federation issuer's URL. Null when the presented credential failed verification.

        - `ip_address: optional string or null`

        - `subject: optional string or null`

          The provider's verified identifier for the caller; its form depends on the provider.

        - `user_agent: optional string or null`

      - `AttestedDeviceActor object`

        An attested mobile device authenticated via Apple App Attest.

        - `type: optional "attested_device_actor"`

          default: attested_device_actor

        - `external_client_id: string`

        - `kid_hash: string`

        - `ip_address: optional string or null`

        - `user_agent: optional string or null`

    - `request_type: string`

    - `id: optional string`

      Unique identifier for the activity e.g. 'activity_abcd1234'

    - `created_at: optional string`

      When this activity occurred.

      format: date-time

    - `organization_id: optional string or null`

      Organization ID this activity is associated with

    - `organization_uuid: optional string or null`

      Organization UUID where the activity occurred. Null when the activity is not tied to an organization (for example, login and logout events or calls to the Compliance API).

  - `AdminRequestResolved object`

    A member's request for admin action, such as a request for the Developer role, was approved or dismissed. Recorded even when the decision changed nothing else about the member.

    - `type: optional "admin_request_resolved"`

      default: admin_request_resolved

    - `actor: APIActor or UserActor or UnauthenticatedUserActor or 9 more`

      - `APIActor object`

        - `type: optional "api_actor"`

          default: api_actor

        - `api_key_id: string`

        - `ip_address: string`

        - `user_agent: string`

      - `UserActor object`

        - `type: optional "user_actor"`

          default: user_actor

        - `email_address: string`

          format: email

        - `ip_address: string`

        - `user_agent: string`

        - `user_id: string`

      - `UnauthenticatedUserActor object`

        - `type: optional "unauthenticated_user_actor"`

          default: unauthenticated_user_actor

        - `ip_address: string`

        - `user_agent: string`

        - `unauthenticated_email_address: optional string or null`

          format: email

      - `AnthropicActor object`

        - `type: optional "anthropic_actor"`

          default: anthropic_actor

        - `email_address: optional string or null`

          format: email

      - `SystemActor object`

        Automated background processing performed by Anthropic systems, acting
        without a user or customer credential.

        - `type: optional "system_actor"`

          default: system_actor

        - `service: optional string or null`

          Name of the automated process that performed the action, when known.

      - `AgentActor object`

        An agent acting under its own identity rather than a user's.

        - `type: optional "agent_actor"`

          default: agent_actor

        - `agent_id: string`

          The agent's ID, such as "cagt_01HX...".

      - `AdminAPIKeyActor object`

        - `type: optional "admin_api_key_actor"`

          default: admin_api_key_actor

        - `admin_api_key_id: string`

        - `ip_address: string`

        - `user_agent: string`

      - `ServiceAccountActor object`

        - `type: optional "service_account_actor"`

          default: service_account_actor

        - `ip_address: string`

        - `service_account_id: string`

        - `user_agent: string`

      - `ScimDirectorySyncActor object`

        - `type: optional "scim_directory_sync_actor"`

          default: scim_directory_sync_actor

        - `directory_id: string`

        - `workos_event_id: string`

        - `idp_connection_type: optional string or null`

      - `FederatedIdentityActor object`

        A federated external workload authenticated via a verified OIDC token.

        Carries the verified issuer, subject, and audience claims from the
        presented JWT.

        - `type: optional "federated_identity_actor"`

          default: federated_identity_actor

        - `issuer: string`

        - `subject: string`

        - `audience: optional array of string`

        - `ip_address: optional string or null`

        - `user_agent: optional string or null`

      - `FederatedActor object`

        An external identity asserted by a trusted provider — a cloud-provider
        gateway or a customer-registered federation issuer — acting without an
        Anthropic-provisioned account or service account.

        - `type: optional "federated_actor"`

          default: federated_actor

        - `provider: Aws or Azure or Gcp or Oidc`

          - `Aws object`

            Asserting party: the AWS account the organization is bound to.

            - `type: optional "aws"`

              default: aws

            - `account_id: string`

            - `signed_principal: string`

              The AWS-signed ARN of the IAM principal that requested the token.

          - `Azure object`

            Asserting party: the Azure subscription the organization is bound to.

            - `type: optional "azure"`

              default: azure

            - `subscription_id: string`

          - `Gcp object`

            Asserting party: the GCP project the organization is bound to.

            - `type: optional "gcp"`

              default: gcp

            - `project_number: string`

          - `Oidc object`

            Asserting party: a customer-registered OIDC federation issuer.

            - `type: optional "oidc"`

              default: oidc

            - `issuer: optional string or null`

              The federation issuer's URL. Null when the presented credential failed verification.

        - `ip_address: optional string or null`

        - `subject: optional string or null`

          The provider's verified identifier for the caller; its form depends on the provider.

        - `user_agent: optional string or null`

      - `AttestedDeviceActor object`

        An attested mobile device authenticated via Apple App Attest.

        - `type: optional "attested_device_actor"`

          default: attested_device_actor

        - `external_client_id: string`

        - `kid_hash: string`

        - `ip_address: optional string or null`

        - `user_agent: optional string or null`

    - `admin_request_id: string`

      Tagged ID (adrq_...) of the request that was answered.

    - `decision: "approved" or "dismissed" or "unspecified"`

      Whether the request was approved or dismissed.

      - `"approved"`

      - `"dismissed"`

      - `"unspecified"`

    - `request_type: string`

      The kind of request that was answered, for example "role_upgrade".

    - `id: optional string`

      Unique identifier for the activity e.g. 'activity_abcd1234'

    - `created_at: optional string`

      When this activity occurred.

      format: date-time

    - `organization_id: optional string or null`

      Organization ID this activity is associated with

    - `organization_uuid: optional string or null`

      Organization UUID where the activity occurred. Null when the activity is not tied to an organization (for example, login and logout events or calls to the Compliance API).

    - `requested_role: optional string or null`

      The role the member asked for, when the request was for a role.

    - `requester_user_id: optional string or null`

      The member who filed the request; unset for request types filed by no member account.

    - `resolution: optional "decision" or "unspecified" or null`

      How the request was resolved. `decision`: an admin of the organization approved or dismissed it. Omitted on records stored before this field existed. Values may be added over time.

      - `"decision"`

      - `"unspecified"`

  - `AdminSetupChecklistStepDelegated object`

    A step of the Claude Enterprise admin setup checklist was delegated to a teammate — an organization member, or an email address that has not joined the organization yet — replacing any earlier delegation of that step.

    - `type: optional "admin_setup_checklist_step_delegated"`

      default: admin_setup_checklist_step_delegated

    - `actor: APIActor or UserActor or UnauthenticatedUserActor or 9 more`

      - `APIActor object`

        - `type: optional "api_actor"`

          default: api_actor

        - `api_key_id: string`

        - `ip_address: string`

        - `user_agent: string`

      - `UserActor object`

        - `type: optional "user_actor"`

          default: user_actor

        - `email_address: string`

          format: email

        - `ip_address: string`

        - `user_agent: string`

        - `user_id: string`

      - `UnauthenticatedUserActor object`

        - `type: optional "unauthenticated_user_actor"`

          default: unauthenticated_user_actor

        - `ip_address: string`

        - `user_agent: string`

        - `unauthenticated_email_address: optional string or null`

          format: email

      - `AnthropicActor object`

        - `type: optional "anthropic_actor"`

          default: anthropic_actor

        - `email_address: optional string or null`

          format: email

      - `SystemActor object`

        Automated background processing performed by Anthropic systems, acting
        without a user or customer credential.

        - `type: optional "system_actor"`

          default: system_actor

        - `service: optional string or null`

          Name of the automated process that performed the action, when known.

      - `AgentActor object`

        An agent acting under its own identity rather than a user's.

        - `type: optional "agent_actor"`

          default: agent_actor

        - `agent_id: string`

          The agent's ID, such as "cagt_01HX...".

      - `AdminAPIKeyActor object`

        - `type: optional "admin_api_key_actor"`

          default: admin_api_key_actor

        - `admin_api_key_id: string`

        - `ip_address: string`

        - `user_agent: string`

      - `ServiceAccountActor object`

        - `type: optional "service_account_actor"`

          default: service_account_actor

        - `ip_address: string`

        - `service_account_id: string`

        - `user_agent: string`

      - `ScimDirectorySyncActor object`

        - `type: optional "scim_directory_sync_actor"`

          default: scim_directory_sync_actor

        - `directory_id: string`

        - `workos_event_id: string`

        - `idp_connection_type: optional string or null`

      - `FederatedIdentityActor object`

        A federated external workload authenticated via a verified OIDC token.

        Carries the verified issuer, subject, and audience claims from the
        presented JWT.

        - `type: optional "federated_identity_actor"`

          default: federated_identity_actor

        - `issuer: string`

        - `subject: string`

        - `audience: optional array of string`

        - `ip_address: optional string or null`

        - `user_agent: optional string or null`

      - `FederatedActor object`

        An external identity asserted by a trusted provider — a cloud-provider
        gateway or a customer-registered federation issuer — acting without an
        Anthropic-provisioned account or service account.

        - `type: optional "federated_actor"`

          default: federated_actor

        - `provider: Aws or Azure or Gcp or Oidc`

          - `Aws object`

            Asserting party: the AWS account the organization is bound to.

            - `type: optional "aws"`

              default: aws

            - `account_id: string`

            - `signed_principal: string`

              The AWS-signed ARN of the IAM principal that requested the token.

          - `Azure object`

            Asserting party: the Azure subscription the organization is bound to.

            - `type: optional "azure"`

              default: azure

            - `subscription_id: string`

          - `Gcp object`

            Asserting party: the GCP project the organization is bound to.

            - `type: optional "gcp"`

              default: gcp

            - `project_number: string`

          - `Oidc object`

            Asserting party: a customer-registered OIDC federation issuer.

            - `type: optional "oidc"`

              default: oidc

            - `issuer: optional string or null`

              The federation issuer's URL. Null when the presented credential failed verification.

        - `ip_address: optional string or null`

        - `subject: optional string or null`

          The provider's verified identifier for the caller; its form depends on the provider.

        - `user_agent: optional string or null`

      - `AttestedDeviceActor object`

        An attested mobile device authenticated via Apple App Attest.

        - `type: optional "attested_device_actor"`

          default: attested_device_actor

        - `external_client_id: string`

        - `kid_hash: string`

        - `ip_address: optional string or null`

        - `user_agent: optional string or null`

    - `step: string`

      The checklist step that was delegated, for example `enable_sso` or `verify_domain`.

    - `id: optional string`

      Unique identifier for the activity e.g. 'activity_abcd1234'

    - `created_at: optional string`

      When this activity occurred.

      format: date-time

    - `delegate_email: optional string or null`

      Email address the step was delegated to; present only when the delegate is not yet an organization member.

    - `delegate_user_id: optional string or null`

      Tagged ID of the organization member the step was delegated to; absent when the step was delegated to an email address that has not joined the organization.

    - `organization_id: optional string or null`

      Organization ID this activity is associated with

    - `organization_uuid: optional string or null`

      Organization UUID where the activity occurred. Null when the activity is not tied to an organization (for example, login and logout events or calls to the Compliance API).

  - `AdminSetupChecklistStepDelegationCancelled object`

    The delegation of a Claude Enterprise admin setup checklist step was cancelled.

    - `type: optional "admin_setup_checklist_step_delegation_cancelled"`

      default: admin_setup_checklist_step_delegation_cancelled

    - `actor: APIActor or UserActor or UnauthenticatedUserActor or 9 more`

      - `APIActor object`

        - `type: optional "api_actor"`

          default: api_actor

        - `api_key_id: string`

        - `ip_address: string`

        - `user_agent: string`

      - `UserActor object`

        - `type: optional "user_actor"`

          default: user_actor

        - `email_address: string`

          format: email

        - `ip_address: string`

        - `user_agent: string`

        - `user_id: string`

      - `UnauthenticatedUserActor object`

        - `type: optional "unauthenticated_user_actor"`

          default: unauthenticated_user_actor

        - `ip_address: string`

        - `user_agent: string`

        - `unauthenticated_email_address: optional string or null`

          format: email

      - `AnthropicActor object`

        - `type: optional "anthropic_actor"`

          default: anthropic_actor

        - `email_address: optional string or null`

          format: email

      - `SystemActor object`

        Automated background processing performed by Anthropic systems, acting
        without a user or customer credential.

        - `type: optional "system_actor"`

          default: system_actor

        - `service: optional string or null`

          Name of the automated process that performed the action, when known.

      - `AgentActor object`

        An agent acting under its own identity rather than a user's.

        - `type: optional "agent_actor"`

          default: agent_actor

        - `agent_id: string`

          The agent's ID, such as "cagt_01HX...".

      - `AdminAPIKeyActor object`

        - `type: optional "admin_api_key_actor"`

          default: admin_api_key_actor

        - `admin_api_key_id: string`

        - `ip_address: string`

        - `user_agent: string`

      - `ServiceAccountActor object`

        - `type: optional "service_account_actor"`

          default: service_account_actor

        - `ip_address: string`

        - `service_account_id: string`

        - `user_agent: string`

      - `ScimDirectorySyncActor object`

        - `type: optional "scim_directory_sync_actor"`

          default: scim_directory_sync_actor

        - `directory_id: string`

        - `workos_event_id: string`

        - `idp_connection_type: optional string or null`

      - `FederatedIdentityActor object`

        A federated external workload authenticated via a verified OIDC token.

        Carries the verified issuer, subject, and audience claims from the
        presented JWT.

        - `type: optional "federated_identity_actor"`

          default: federated_identity_actor

        - `issuer: string`

        - `subject: string`

        - `audience: optional array of string`

        - `ip_address: optional string or null`

        - `user_agent: optional string or null`

      - `FederatedActor object`

        An external identity asserted by a trusted provider — a cloud-provider
        gateway or a customer-registered federation issuer — acting without an
        Anthropic-provisioned account or service account.

        - `type: optional "federated_actor"`

          default: federated_actor

        - `provider: Aws or Azure or Gcp or Oidc`

          - `Aws object`

            Asserting party: the AWS account the organization is bound to.

            - `type: optional "aws"`

              default: aws

            - `account_id: string`

            - `signed_principal: string`

              The AWS-signed ARN of the IAM principal that requested the token.

          - `Azure object`

            Asserting party: the Azure subscription the organization is bound to.

            - `type: optional "azure"`

              default: azure

            - `subscription_id: string`

          - `Gcp object`

            Asserting party: the GCP project the organization is bound to.

            - `type: optional "gcp"`

              default: gcp

            - `project_number: string`

          - `Oidc object`

            Asserting party: a customer-registered OIDC federation issuer.

            - `type: optional "oidc"`

              default: oidc

            - `issuer: optional string or null`

              The federation issuer's URL. Null when the presented credential failed verification.

        - `ip_address: optional string or null`

        - `subject: optional string or null`

          The provider's verified identifier for the caller; its form depends on the provider.

        - `user_agent: optional string or null`

      - `AttestedDeviceActor object`

        An attested mobile device authenticated via Apple App Attest.

        - `type: optional "attested_device_actor"`

          default: attested_device_actor

        - `external_client_id: string`

        - `kid_hash: string`

        - `ip_address: optional string or null`

        - `user_agent: optional string or null`

    - `step: string`

      The checklist step whose delegation was cancelled.

    - `id: optional string`

      Unique identifier for the activity e.g. 'activity_abcd1234'

    - `created_at: optional string`

      When this activity occurred.

      format: date-time

    - `organization_id: optional string or null`

      Organization ID this activity is associated with

    - `organization_uuid: optional string or null`

      Organization UUID where the activity occurred. Null when the activity is not tied to an organization (for example, login and logout events or calls to the Compliance API).

  - `AgeVerified object`

    User age was verified.

    This activity type is retired: this feed no longer records age
    verifications. Activities of this type recorded earlier are still returned.

    - `type: optional "age_verified"`

      default: age_verified

    - `actor: APIActor or UserActor or UnauthenticatedUserActor or 9 more`

      - `APIActor object`

        - `type: optional "api_actor"`

          default: api_actor

        - `api_key_id: string`

        - `ip_address: string`

        - `user_agent: string`

      - `UserActor object`

        - `type: optional "user_actor"`

          default: user_actor

        - `email_address: string`

          format: email

        - `ip_address: string`

        - `user_agent: string`

        - `user_id: string`

      - `UnauthenticatedUserActor object`

        - `type: optional "unauthenticated_user_actor"`

          default: unauthenticated_user_actor

        - `ip_address: string`

        - `user_agent: string`

        - `unauthenticated_email_address: optional string or null`

          format: email

      - `AnthropicActor object`

        - `type: optional "anthropic_actor"`

          default: anthropic_actor

        - `email_address: optional string or null`

          format: email

      - `SystemActor object`

        Automated background processing performed by Anthropic systems, acting
        without a user or customer credential.

        - `type: optional "system_actor"`

          default: system_actor

        - `service: optional string or null`

          Name of the automated process that performed the action, when known.

      - `AgentActor object`

        An agent acting under its own identity rather than a user's.

        - `type: optional "agent_actor"`

          default: agent_actor

        - `agent_id: string`

          The agent's ID, such as "cagt_01HX...".

      - `AdminAPIKeyActor object`

        - `type: optional "admin_api_key_actor"`

          default: admin_api_key_actor

        - `admin_api_key_id: string`

        - `ip_address: string`

        - `user_agent: string`

      - `ServiceAccountActor object`

        - `type: optional "service_account_actor"`

          default: service_account_actor

        - `ip_address: string`

        - `service_account_id: string`

        - `user_agent: string`

      - `ScimDirectorySyncActor object`

        - `type: optional "scim_directory_sync_actor"`

          default: scim_directory_sync_actor

        - `directory_id: string`

        - `workos_event_id: string`

        - `idp_connection_type: optional string or null`

      - `FederatedIdentityActor object`

        A federated external workload authenticated via a verified OIDC token.

        Carries the verified issuer, subject, and audience claims from the
        presented JWT.

        - `type: optional "federated_identity_actor"`

          default: federated_identity_actor

        - `issuer: string`

        - `subject: string`

        - `audience: optional array of string`

        - `ip_address: optional string or null`

        - `user_agent: optional string or null`

      - `FederatedActor object`

        An external identity asserted by a trusted provider — a cloud-provider
        gateway or a customer-registered federation issuer — acting without an
        Anthropic-provisioned account or service account.

        - `type: optional "federated_actor"`

          default: federated_actor

        - `provider: Aws or Azure or Gcp or Oidc`

          - `Aws object`

            Asserting party: the AWS account the organization is bound to.

            - `type: optional "aws"`

              default: aws

            - `account_id: string`

            - `signed_principal: string`

              The AWS-signed ARN of the IAM principal that requested the token.

          - `Azure object`

            Asserting party: the Azure subscription the organization is bound to.

            - `type: optional "azure"`

              default: azure

            - `subscription_id: string`

          - `Gcp object`

            Asserting party: the GCP project the organization is bound to.

            - `type: optional "gcp"`

              default: gcp

            - `project_number: string`

          - `Oidc object`

            Asserting party: a customer-registered OIDC federation issuer.

            - `type: optional "oidc"`

              default: oidc

            - `issuer: optional string or null`

              The federation issuer's URL. Null when the presented credential failed verification.

        - `ip_address: optional string or null`

        - `subject: optional string or null`

          The provider's verified identifier for the caller; its form depends on the provider.

        - `user_agent: optional string or null`

      - `AttestedDeviceActor object`

        An attested mobile device authenticated via Apple App Attest.

        - `type: optional "attested_device_actor"`

          default: attested_device_actor

        - `external_client_id: string`

        - `kid_hash: string`

        - `ip_address: optional string or null`

        - `user_agent: optional string or null`

    - `id: optional string`

      Unique identifier for the activity e.g. 'activity_abcd1234'

    - `created_at: optional string`

      When this activity occurred.

      format: date-time

    - `organization_id: optional string or null`

      Organization ID this activity is associated with

    - `organization_uuid: optional string or null`

      Organization UUID where the activity occurred. Null when the activity is not tied to an organization (for example, login and logout events or calls to the Compliance API).

  - `AnonymousMobileLoginAttempted object`

    Anonymous mobile login was attempted.

    - `type: optional "anonymous_mobile_login_attempted"`

      default: anonymous_mobile_login_attempted

    - `actor: APIActor or UserActor or UnauthenticatedUserActor or 9 more`

      - `APIActor object`

        - `type: optional "api_actor"`

          default: api_actor

        - `api_key_id: string`

        - `ip_address: string`

        - `user_agent: string`

      - `UserActor object`

        - `type: optional "user_actor"`

          default: user_actor

        - `email_address: string`

          format: email

        - `ip_address: string`

        - `user_agent: string`

        - `user_id: string`

      - `UnauthenticatedUserActor object`

        - `type: optional "unauthenticated_user_actor"`

          default: unauthenticated_user_actor

        - `ip_address: string`

        - `user_agent: string`

        - `unauthenticated_email_address: optional string or null`

          format: email

      - `AnthropicActor object`

        - `type: optional "anthropic_actor"`

          default: anthropic_actor

        - `email_address: optional string or null`

          format: email

      - `SystemActor object`

        Automated background processing performed by Anthropic systems, acting
        without a user or customer credential.

        - `type: optional "system_actor"`

          default: system_actor

        - `service: optional string or null`

          Name of the automated process that performed the action, when known.

      - `AgentActor object`

        An agent acting under its own identity rather than a user's.

        - `type: optional "agent_actor"`

          default: agent_actor

        - `agent_id: string`

          The agent's ID, such as "cagt_01HX...".

      - `AdminAPIKeyActor object`

        - `type: optional "admin_api_key_actor"`

          default: admin_api_key_actor

        - `admin_api_key_id: string`

        - `ip_address: string`

        - `user_agent: string`

      - `ServiceAccountActor object`

        - `type: optional "service_account_actor"`

          default: service_account_actor

        - `ip_address: string`

        - `service_account_id: string`

        - `user_agent: string`

      - `ScimDirectorySyncActor object`

        - `type: optional "scim_directory_sync_actor"`

          default: scim_directory_sync_actor

        - `directory_id: string`

        - `workos_event_id: string`

        - `idp_connection_type: optional string or null`

      - `FederatedIdentityActor object`

        A federated external workload authenticated via a verified OIDC token.

        Carries the verified issuer, subject, and audience claims from the
        presented JWT.

        - `type: optional "federated_identity_actor"`

          default: federated_identity_actor

        - `issuer: string`

        - `subject: string`

        - `audience: optional array of string`

        - `ip_address: optional string or null`

        - `user_agent: optional string or null`

      - `FederatedActor object`

        An external identity asserted by a trusted provider — a cloud-provider
        gateway or a customer-registered federation issuer — acting without an
        Anthropic-provisioned account or service account.

        - `type: optional "federated_actor"`

          default: federated_actor

        - `provider: Aws or Azure or Gcp or Oidc`

          - `Aws object`

            Asserting party: the AWS account the organization is bound to.

            - `type: optional "aws"`

              default: aws

            - `account_id: string`

            - `signed_principal: string`

              The AWS-signed ARN of the IAM principal that requested the token.

          - `Azure object`

            Asserting party: the Azure subscription the organization is bound to.

            - `type: optional "azure"`

              default: azure

            - `subscription_id: string`

          - `Gcp object`

            Asserting party: the GCP project the organization is bound to.

            - `type: optional "gcp"`

              default: gcp

            - `project_number: string`

          - `Oidc object`

            Asserting party: a customer-registered OIDC federation issuer.

            - `type: optional "oidc"`

              default: oidc

            - `issuer: optional string or null`

              The federation issuer's URL. Null when the presented credential failed verification.

        - `ip_address: optional string or null`

        - `subject: optional string or null`

          The provider's verified identifier for the caller; its form depends on the provider.

        - `user_agent: optional string or null`

      - `AttestedDeviceActor object`

        An attested mobile device authenticated via Apple App Attest.

        - `type: optional "attested_device_actor"`

          default: attested_device_actor

        - `external_client_id: string`

        - `kid_hash: string`

        - `ip_address: optional string or null`

        - `user_agent: optional string or null`

    - `id: optional string`

      Unique identifier for the activity e.g. 'activity_abcd1234'

    - `created_at: optional string`

      When this activity occurred.

      format: date-time

    - `organization_id: optional string or null`

      Organization ID this activity is associated with

    - `organization_uuid: optional string or null`

      Organization UUID where the activity occurred. Null when the activity is not tied to an organization (for example, login and logout events or calls to the Compliance API).

  - `AnthropicAccess object`

    An Anthropic employee accessed customer data under a permitted access reason.

    - `type: optional "anthropic_access"`

      default: anthropic_access

    - `actor: APIActor or UserActor or UnauthenticatedUserActor or 9 more`

      - `APIActor object`

        - `type: optional "api_actor"`

          default: api_actor

        - `api_key_id: string`

        - `ip_address: string`

        - `user_agent: string`

      - `UserActor object`

        - `type: optional "user_actor"`

          default: user_actor

        - `email_address: string`

          format: email

        - `ip_address: string`

        - `user_agent: string`

        - `user_id: string`

      - `UnauthenticatedUserActor object`

        - `type: optional "unauthenticated_user_actor"`

          default: unauthenticated_user_actor

        - `ip_address: string`

        - `user_agent: string`

        - `unauthenticated_email_address: optional string or null`

          format: email

      - `AnthropicActor object`

        - `type: optional "anthropic_actor"`

          default: anthropic_actor

        - `email_address: optional string or null`

          format: email

      - `SystemActor object`

        Automated background processing performed by Anthropic systems, acting
        without a user or customer credential.

        - `type: optional "system_actor"`

          default: system_actor

        - `service: optional string or null`

          Name of the automated process that performed the action, when known.

      - `AgentActor object`

        An agent acting under its own identity rather than a user's.

        - `type: optional "agent_actor"`

          default: agent_actor

        - `agent_id: string`

          The agent's ID, such as "cagt_01HX...".

      - `AdminAPIKeyActor object`

        - `type: optional "admin_api_key_actor"`

          default: admin_api_key_actor

        - `admin_api_key_id: string`

        - `ip_address: string`

        - `user_agent: string`

      - `ServiceAccountActor object`

        - `type: optional "service_account_actor"`

          default: service_account_actor

        - `ip_address: string`

        - `service_account_id: string`

        - `user_agent: string`

      - `ScimDirectorySyncActor object`

        - `type: optional "scim_directory_sync_actor"`

          default: scim_directory_sync_actor

        - `directory_id: string`

        - `workos_event_id: string`

        - `idp_connection_type: optional string or null`

      - `FederatedIdentityActor object`

        A federated external workload authenticated via a verified OIDC token.

        Carries the verified issuer, subject, and audience claims from the
        presented JWT.

        - `type: optional "federated_identity_actor"`

          default: federated_identity_actor

        - `issuer: string`

        - `subject: string`

        - `audience: optional array of string`

        - `ip_address: optional string or null`

        - `user_agent: optional string or null`

      - `FederatedActor object`

        An external identity asserted by a trusted provider — a cloud-provider
        gateway or a customer-registered federation issuer — acting without an
        Anthropic-provisioned account or service account.

        - `type: optional "federated_actor"`

          default: federated_actor

        - `provider: Aws or Azure or Gcp or Oidc`

          - `Aws object`

            Asserting party: the AWS account the organization is bound to.

            - `type: optional "aws"`

              default: aws

            - `account_id: string`

            - `signed_principal: string`

              The AWS-signed ARN of the IAM principal that requested the token.

          - `Azure object`

            Asserting party: the Azure subscription the organization is bound to.

            - `type: optional "azure"`

              default: azure

            - `subscription_id: string`

          - `Gcp object`

            Asserting party: the GCP project the organization is bound to.

            - `type: optional "gcp"`

              default: gcp

            - `project_number: string`

          - `Oidc object`

            Asserting party: a customer-registered OIDC federation issuer.

            - `type: optional "oidc"`

              default: oidc

            - `issuer: optional string or null`

              The federation issuer's URL. Null when the presented credential failed verification.

        - `ip_address: optional string or null`

        - `subject: optional string or null`

          The provider's verified identifier for the caller; its form depends on the provider.

        - `user_agent: optional string or null`

      - `AttestedDeviceActor object`

        An attested mobile device authenticated via Apple App Attest.

        - `type: optional "attested_device_actor"`

          default: attested_device_actor

        - `external_client_id: string`

        - `kid_hash: string`

        - `ip_address: optional string or null`

        - `user_agent: optional string or null`

    - `reason_code: "incident_response" or "safety_review" or "unspecified"`

      The permitted access reason under which the data was accessed.

      - `"incident_response"`

      - `"safety_review"`

      - `"unspecified"`

    - `id: optional string`

      Unique identifier for the activity e.g. 'activity_abcd1234'

    - `accessed_at: optional string or null`

      When the data was accessed.

      format: date-time

    - `accessor_department: optional string or null`

      The team or department of the Anthropic employee who accessed the data.

    - `created_at: optional string`

      When this activity occurred.

      format: date-time

    - `organization_id: optional string or null`

      Organization ID this activity is associated with

    - `organization_uuid: optional string or null`

      Organization UUID where the activity occurred. Null when the activity is not tied to an organization (for example, login and logout events or calls to the Compliance API).

    - `resource_details: optional object or null`

      The resource that was accessed. Some records do not name one.

      - `type: string`

        The kind of resource, for example "message" (a Messages API request). More kinds will be added, so clients should accept any value.

      - `id: string`

        The resource's identifier as the organization knows it, e.g. the tagged ID "msg_01HX...".

    - `transparency_log_leaf_index: optional number or null`

      The transparency log's org-scoped leaf index for this activity, when it was ingested through the tamper-evident log. An UNVERIFIED lookup hint: presence is never evidence of log inclusion — verify via the log's inclusion proof before treating the activity as tamper-logged. Absent for activities recorded before transparency-log coverage or outside it.

    - `user_profile_id: optional string or null`

      Tagged ID of the user profile the accessed data was created under, e.g. "uprof_01HX...". Present only when the data was created under a user profile.

    - `workspace_id: optional string or null`

      Tagged workspace ID, e.g. "wrkspc_01HX...". Not set when the data is not attributed to a workspace.

    - `workspace_uuid: optional string or null`

      **Deprecated**

      The workspace's ID as a UUID. Deprecated: use workspace_id instead.

  - `APIKeyCreated object`

    Activity logged when a new API key is created.

    - `type: optional "api_key_created"`

      default: api_key_created

    - `actor: APIActor or UserActor or UnauthenticatedUserActor or 9 more`

      - `APIActor object`

        - `type: optional "api_actor"`

          default: api_actor

        - `api_key_id: string`

        - `ip_address: string`

        - `user_agent: string`

      - `UserActor object`

        - `type: optional "user_actor"`

          default: user_actor

        - `email_address: string`

          format: email

        - `ip_address: string`

        - `user_agent: string`

        - `user_id: string`

      - `UnauthenticatedUserActor object`

        - `type: optional "unauthenticated_user_actor"`

          default: unauthenticated_user_actor

        - `ip_address: string`

        - `user_agent: string`

        - `unauthenticated_email_address: optional string or null`

          format: email

      - `AnthropicActor object`

        - `type: optional "anthropic_actor"`

          default: anthropic_actor

        - `email_address: optional string or null`

          format: email

      - `SystemActor object`

        Automated background processing performed by Anthropic systems, acting
        without a user or customer credential.

        - `type: optional "system_actor"`

          default: system_actor

        - `service: optional string or null`

          Name of the automated process that performed the action, when known.

      - `AgentActor object`

        An agent acting under its own identity rather than a user's.

        - `type: optional "agent_actor"`

          default: agent_actor

        - `agent_id: string`

          The agent's ID, such as "cagt_01HX...".

      - `AdminAPIKeyActor object`

        - `type: optional "admin_api_key_actor"`

          default: admin_api_key_actor

        - `admin_api_key_id: string`

        - `ip_address: string`

        - `user_agent: string`

      - `ServiceAccountActor object`

        - `type: optional "service_account_actor"`

          default: service_account_actor

        - `ip_address: string`

        - `service_account_id: string`

        - `user_agent: string`

      - `ScimDirectorySyncActor object`

        - `type: optional "scim_directory_sync_actor"`

          default: scim_directory_sync_actor

        - `directory_id: string`

        - `workos_event_id: string`

        - `idp_connection_type: optional string or null`

      - `FederatedIdentityActor object`

        A federated external workload authenticated via a verified OIDC token.

        Carries the verified issuer, subject, and audience claims from the
        presented JWT.

        - `type: optional "federated_identity_actor"`

          default: federated_identity_actor

        - `issuer: string`

        - `subject: string`

        - `audience: optional array of string`

        - `ip_address: optional string or null`

        - `user_agent: optional string or null`

      - `FederatedActor object`

        An external identity asserted by a trusted provider — a cloud-provider
        gateway or a customer-registered federation issuer — acting without an
        Anthropic-provisioned account or service account.

        - `type: optional "federated_actor"`

          default: federated_actor

        - `provider: Aws or Azure or Gcp or Oidc`

          - `Aws object`

            Asserting party: the AWS account the organization is bound to.

            - `type: optional "aws"`

              default: aws

            - `account_id: string`

            - `signed_principal: string`

              The AWS-signed ARN of the IAM principal that requested the token.

          - `Azure object`

            Asserting party: the Azure subscription the organization is bound to.

            - `type: optional "azure"`

              default: azure

            - `subscription_id: string`

          - `Gcp object`

            Asserting party: the GCP project the organization is bound to.

            - `type: optional "gcp"`

              default: gcp

            - `project_number: string`

          - `Oidc object`

            Asserting party: a customer-registered OIDC federation issuer.

            - `type: optional "oidc"`

              default: oidc

            - `issuer: optional string or null`

              The federation issuer's URL. Null when the presented credential failed verification.

        - `ip_address: optional string or null`

        - `subject: optional string or null`

          The provider's verified identifier for the caller; its form depends on the provider.

        - `user_agent: optional string or null`

      - `AttestedDeviceActor object`

        An attested mobile device authenticated via Apple App Attest.

        - `type: optional "attested_device_actor"`

          default: attested_device_actor

        - `external_client_id: string`

        - `kid_hash: string`

        - `ip_address: optional string or null`

        - `user_agent: optional string or null`

    - `api_key_id: string`

      The tagged ID of the created API key

    - `id: optional string`

      Unique identifier for the activity e.g. 'activity_abcd1234'

    - `created_at: optional string`

      When this activity occurred.

      format: date-time

    - `organization_id: optional string or null`

      Organization ID this activity is associated with

    - `organization_uuid: optional string or null`

      Organization UUID where the activity occurred. Null when the activity is not tied to an organization (for example, login and logout events or calls to the Compliance API).

    - `restricted_to_organization: optional boolean or null`

      Whether the key was restricted to the creating organization, rather than granted access across the whole parent organization

    - `scopes: optional array of string`

      The scopes for this API key

  - `AppleWatchLoginSucceeded object`

    A user's Apple Watch was signed in to Claude through the Claude app on their iPhone.

    - `type: optional "apple_watch_login_succeeded"`

      default: apple_watch_login_succeeded

    - `actor: APIActor or UserActor or UnauthenticatedUserActor or 9 more`

      - `APIActor object`

        - `type: optional "api_actor"`

          default: api_actor

        - `api_key_id: string`

        - `ip_address: string`

        - `user_agent: string`

      - `UserActor object`

        - `type: optional "user_actor"`

          default: user_actor

        - `email_address: string`

          format: email

        - `ip_address: string`

        - `user_agent: string`

        - `user_id: string`

      - `UnauthenticatedUserActor object`

        - `type: optional "unauthenticated_user_actor"`

          default: unauthenticated_user_actor

        - `ip_address: string`

        - `user_agent: string`

        - `unauthenticated_email_address: optional string or null`

          format: email

      - `AnthropicActor object`

        - `type: optional "anthropic_actor"`

          default: anthropic_actor

        - `email_address: optional string or null`

          format: email

      - `SystemActor object`

        Automated background processing performed by Anthropic systems, acting
        without a user or customer credential.

        - `type: optional "system_actor"`

          default: system_actor

        - `service: optional string or null`

          Name of the automated process that performed the action, when known.

      - `AgentActor object`

        An agent acting under its own identity rather than a user's.

        - `type: optional "agent_actor"`

          default: agent_actor

        - `agent_id: string`

          The agent's ID, such as "cagt_01HX...".

      - `AdminAPIKeyActor object`

        - `type: optional "admin_api_key_actor"`

          default: admin_api_key_actor

        - `admin_api_key_id: string`

        - `ip_address: string`

        - `user_agent: string`

      - `ServiceAccountActor object`

        - `type: optional "service_account_actor"`

          default: service_account_actor

        - `ip_address: string`

        - `service_account_id: string`

        - `user_agent: string`

      - `ScimDirectorySyncActor object`

        - `type: optional "scim_directory_sync_actor"`

          default: scim_directory_sync_actor

        - `directory_id: string`

        - `workos_event_id: string`

        - `idp_connection_type: optional string or null`

      - `FederatedIdentityActor object`

        A federated external workload authenticated via a verified OIDC token.

        Carries the verified issuer, subject, and audience claims from the
        presented JWT.

        - `type: optional "federated_identity_actor"`

          default: federated_identity_actor

        - `issuer: string`

        - `subject: string`

        - `audience: optional array of string`

        - `ip_address: optional string or null`

        - `user_agent: optional string or null`

      - `FederatedActor object`

        An external identity asserted by a trusted provider — a cloud-provider
        gateway or a customer-registered federation issuer — acting without an
        Anthropic-provisioned account or service account.

        - `type: optional "federated_actor"`

          default: federated_actor

        - `provider: Aws or Azure or Gcp or Oidc`

          - `Aws object`

            Asserting party: the AWS account the organization is bound to.

            - `type: optional "aws"`

              default: aws

            - `account_id: string`

            - `signed_principal: string`

              The AWS-signed ARN of the IAM principal that requested the token.

          - `Azure object`

            Asserting party: the Azure subscription the organization is bound to.

            - `type: optional "azure"`

              default: azure

            - `subscription_id: string`

          - `Gcp object`

            Asserting party: the GCP project the organization is bound to.

            - `type: optional "gcp"`

              default: gcp

            - `project_number: string`

          - `Oidc object`

            Asserting party: a customer-registered OIDC federation issuer.

            - `type: optional "oidc"`

              default: oidc

            - `issuer: optional string or null`

              The federation issuer's URL. Null when the presented credential failed verification.

        - `ip_address: optional string or null`

        - `subject: optional string or null`

          The provider's verified identifier for the caller; its form depends on the provider.

        - `user_agent: optional string or null`

      - `AttestedDeviceActor object`

        An attested mobile device authenticated via Apple App Attest.

        - `type: optional "attested_device_actor"`

          default: attested_device_actor

        - `external_client_id: string`

        - `kid_hash: string`

        - `ip_address: optional string or null`

        - `user_agent: optional string or null`

    - `id: optional string`

      Unique identifier for the activity e.g. 'activity_abcd1234'

    - `created_at: optional string`

      When this activity occurred.

      format: date-time

    - `organization_id: optional string or null`

      Organization ID this activity is associated with

    - `organization_uuid: optional string or null`

      Organization UUID where the activity occurred. Null when the activity is not tied to an organization (for example, login and logout events or calls to the Compliance API).

  - `ClaudeArtifactAccessFailed object`

    An attempt to access an artifact failed.

    - `type: optional "claude_artifact_access_failed"`

      default: claude_artifact_access_failed

    - `actor: APIActor or UserActor or UnauthenticatedUserActor or 9 more`

      - `APIActor object`

        - `type: optional "api_actor"`

          default: api_actor

        - `api_key_id: string`

        - `ip_address: string`

        - `user_agent: string`

      - `UserActor object`

        - `type: optional "user_actor"`

          default: user_actor

        - `email_address: string`

          format: email

        - `ip_address: string`

        - `user_agent: string`

        - `user_id: string`

      - `UnauthenticatedUserActor object`

        - `type: optional "unauthenticated_user_actor"`

          default: unauthenticated_user_actor

        - `ip_address: string`

        - `user_agent: string`

        - `unauthenticated_email_address: optional string or null`

          format: email

      - `AnthropicActor object`

        - `type: optional "anthropic_actor"`

          default: anthropic_actor

        - `email_address: optional string or null`

          format: email

      - `SystemActor object`

        Automated background processing performed by Anthropic systems, acting
        without a user or customer credential.

        - `type: optional "system_actor"`

          default: system_actor

        - `service: optional string or null`

          Name of the automated process that performed the action, when known.

      - `AgentActor object`

        An agent acting under its own identity rather than a user's.

        - `type: optional "agent_actor"`

          default: agent_actor

        - `agent_id: string`

          The agent's ID, such as "cagt_01HX...".

      - `AdminAPIKeyActor object`

        - `type: optional "admin_api_key_actor"`

          default: admin_api_key_actor

        - `admin_api_key_id: string`

        - `ip_address: string`

        - `user_agent: string`

      - `ServiceAccountActor object`

        - `type: optional "service_account_actor"`

          default: service_account_actor

        - `ip_address: string`

        - `service_account_id: string`

        - `user_agent: string`

      - `ScimDirectorySyncActor object`

        - `type: optional "scim_directory_sync_actor"`

          default: scim_directory_sync_actor

        - `directory_id: string`

        - `workos_event_id: string`

        - `idp_connection_type: optional string or null`

      - `FederatedIdentityActor object`

        A federated external workload authenticated via a verified OIDC token.

        Carries the verified issuer, subject, and audience claims from the
        presented JWT.

        - `type: optional "federated_identity_actor"`

          default: federated_identity_actor

        - `issuer: string`

        - `subject: string`

        - `audience: optional array of string`

        - `ip_address: optional string or null`

        - `user_agent: optional string or null`

      - `FederatedActor object`

        An external identity asserted by a trusted provider — a cloud-provider
        gateway or a customer-registered federation issuer — acting without an
        Anthropic-provisioned account or service account.

        - `type: optional "federated_actor"`

          default: federated_actor

        - `provider: Aws or Azure or Gcp or Oidc`

          - `Aws object`

            Asserting party: the AWS account the organization is bound to.

            - `type: optional "aws"`

              default: aws

            - `account_id: string`

            - `signed_principal: string`

              The AWS-signed ARN of the IAM principal that requested the token.

          - `Azure object`

            Asserting party: the Azure subscription the organization is bound to.

            - `type: optional "azure"`

              default: azure

            - `subscription_id: string`

          - `Gcp object`

            Asserting party: the GCP project the organization is bound to.

            - `type: optional "gcp"`

              default: gcp

            - `project_number: string`

          - `Oidc object`

            Asserting party: a customer-registered OIDC federation issuer.

            - `type: optional "oidc"`

              default: oidc

            - `issuer: optional string or null`

              The federation issuer's URL. Null when the presented credential failed verification.

        - `ip_address: optional string or null`

        - `subject: optional string or null`

          The provider's verified identifier for the caller; its form depends on the provider.

        - `user_agent: optional string or null`

      - `AttestedDeviceActor object`

        An attested mobile device authenticated via Apple App Attest.

        - `type: optional "attested_device_actor"`

          default: attested_device_actor

        - `external_client_id: string`

        - `kid_hash: string`

        - `ip_address: optional string or null`

        - `user_agent: optional string or null`

    - `id: optional string`

      Unique identifier for the activity e.g. 'activity_abcd1234'

    - `claude_artifact_id: optional string or null`

      The artifact's identifier, when known.

    - `claude_artifact_version_id: optional string or null`

      The version of the artifact the user attempted to access, when known.

    - `created_at: optional string`

      When this activity occurred.

      format: date-time

    - `organization_id: optional string or null`

      Organization ID this activity is associated with

    - `organization_uuid: optional string or null`

      Organization UUID where the activity occurred. Null when the activity is not tied to an organization (for example, login and logout events or calls to the Compliance API).

    - `reason: optional string or null`

      The reason access was denied, when recorded.

  - `ClaudeArtifactCommented object`

    Comment activity on a published artifact: a comment was added, a thread's resolved state was changed, or a thread was deleted. The actor is the user who performed the action; the comment text itself is stored with the artifact and is not part of this record.

    - `type: optional "claude_artifact_commented"`

      default: claude_artifact_commented

    - `actor: APIActor or UserActor or UnauthenticatedUserActor or 9 more`

      - `APIActor object`

        - `type: optional "api_actor"`

          default: api_actor

        - `api_key_id: string`

        - `ip_address: string`

        - `user_agent: string`

      - `UserActor object`

        - `type: optional "user_actor"`

          default: user_actor

        - `email_address: string`

          format: email

        - `ip_address: string`

        - `user_agent: string`

        - `user_id: string`

      - `UnauthenticatedUserActor object`

        - `type: optional "unauthenticated_user_actor"`

          default: unauthenticated_user_actor

        - `ip_address: string`

        - `user_agent: string`

        - `unauthenticated_email_address: optional string or null`

          format: email

      - `AnthropicActor object`

        - `type: optional "anthropic_actor"`

          default: anthropic_actor

        - `email_address: optional string or null`

          format: email

      - `SystemActor object`

        Automated background processing performed by Anthropic systems, acting
        without a user or customer credential.

        - `type: optional "system_actor"`

          default: system_actor

        - `service: optional string or null`

          Name of the automated process that performed the action, when known.

      - `AgentActor object`

        An agent acting under its own identity rather than a user's.

        - `type: optional "agent_actor"`

          default: agent_actor

        - `agent_id: string`

          The agent's ID, such as "cagt_01HX...".

      - `AdminAPIKeyActor object`

        - `type: optional "admin_api_key_actor"`

          default: admin_api_key_actor

        - `admin_api_key_id: string`

        - `ip_address: string`

        - `user_agent: string`

      - `ServiceAccountActor object`

        - `type: optional "service_account_actor"`

          default: service_account_actor

        - `ip_address: string`

        - `service_account_id: string`

        - `user_agent: string`

      - `ScimDirectorySyncActor object`

        - `type: optional "scim_directory_sync_actor"`

          default: scim_directory_sync_actor

        - `directory_id: string`

        - `workos_event_id: string`

        - `idp_connection_type: optional string or null`

      - `FederatedIdentityActor object`

        A federated external workload authenticated via a verified OIDC token.

        Carries the verified issuer, subject, and audience claims from the
        presented JWT.

        - `type: optional "federated_identity_actor"`

          default: federated_identity_actor

        - `issuer: string`

        - `subject: string`

        - `audience: optional array of string`

        - `ip_address: optional string or null`

        - `user_agent: optional string or null`

      - `FederatedActor object`

        An external identity asserted by a trusted provider — a cloud-provider
        gateway or a customer-registered federation issuer — acting without an
        Anthropic-provisioned account or service account.

        - `type: optional "federated_actor"`

          default: federated_actor

        - `provider: Aws or Azure or Gcp or Oidc`

          - `Aws object`

            Asserting party: the AWS account the organization is bound to.

            - `type: optional "aws"`

              default: aws

            - `account_id: string`

            - `signed_principal: string`

              The AWS-signed ARN of the IAM principal that requested the token.

          - `Azure object`

            Asserting party: the Azure subscription the organization is bound to.

            - `type: optional "azure"`

              default: azure

            - `subscription_id: string`

          - `Gcp object`

            Asserting party: the GCP project the organization is bound to.

            - `type: optional "gcp"`

              default: gcp

            - `project_number: string`

          - `Oidc object`

            Asserting party: a customer-registered OIDC federation issuer.

            - `type: optional "oidc"`

              default: oidc

            - `issuer: optional string or null`

              The federation issuer's URL. Null when the presented credential failed verification.

        - `ip_address: optional string or null`

        - `subject: optional string or null`

          The provider's verified identifier for the caller; its form depends on the provider.

        - `user_agent: optional string or null`

      - `AttestedDeviceActor object`

        An attested mobile device authenticated via Apple App Attest.

        - `type: optional "attested_device_actor"`

          default: attested_device_actor

        - `external_client_id: string`

        - `kid_hash: string`

        - `ip_address: optional string or null`

        - `user_agent: optional string or null`

    - `claude_artifact_id: string`

      The artifact's identifier.

    - `comment_action: "activate_thread" or "asked_resolve" or "create_thread" or 12 more`

      The action recorded: for example a new comment thread, a reply to an existing thread, a thread resolved, reopened, or deleted, a thread's Claude activation granted or revoked, a comment's text rewritten by its author, an existing comment sent to Claude or withdrawn from Claude, or a thread resolved by a Claude session.

      - `"activate_thread"`

      - `"asked_resolve"`

      - `"create_thread"`

      - `"deactivate_thread"`

      - `"delete_comment"`

      - `"delete_thread"`

      - `"edit_comment"`

      - `"move_thread"`

      - `"reopen"`

      - `"reply"`

      - `"resolve"`

      - `"send_to_claude"`

      - `"session_resolve"`

      - `"unsend_to_claude"`

      - `"unspecified"`

    - `id: optional string`

      Unique identifier for the activity e.g. 'activity_abcd1234'

    - `actor_outside_organization: optional boolean or null`

      True when the person who acted belongs to a different organization than the artifact's owner organization, such as someone invited by email who accepted commenter or editor access. Absent on older events; treat absence as false.

    - `claude_artifact_comment_id: optional string or null`

      The comment's identifier. Present when the activity relates to a specific comment, for example a new comment, an author's edit of one, or an existing comment sent to Claude or withdrawn from Claude; absent for thread-level actions performed without a comment, such as resolve, reopen, deletion, an activation change, or a resolve by a Claude session.

    - `claude_artifact_comment_thread_id: optional string or null`

      The comment thread's identifier.

    - `claude_artifact_version_id: optional string or null`

      The artifact version the comment activity applied to, when known.

    - `created_at: optional string`

      When this activity occurred.

      format: date-time

    - `organization_id: optional string or null`

      Organization ID this activity is associated with

    - `organization_uuid: optional string or null`

      Organization UUID where the activity occurred. Null when the activity is not tied to an organization (for example, login and logout events or calls to the Compliance API).

  - `ClaudeArtifactCommentsViewed object`

    An artifact's comments were viewed.

    - `type: optional "claude_artifact_comments_viewed"`

      default: claude_artifact_comments_viewed

    - `actor: APIActor or UserActor or UnauthenticatedUserActor or 9 more`

      - `APIActor object`

        - `type: optional "api_actor"`

          default: api_actor

        - `api_key_id: string`

        - `ip_address: string`

        - `user_agent: string`

      - `UserActor object`

        - `type: optional "user_actor"`

          default: user_actor

        - `email_address: string`

          format: email

        - `ip_address: string`

        - `user_agent: string`

        - `user_id: string`

      - `UnauthenticatedUserActor object`

        - `type: optional "unauthenticated_user_actor"`

          default: unauthenticated_user_actor

        - `ip_address: string`

        - `user_agent: string`

        - `unauthenticated_email_address: optional string or null`

          format: email

      - `AnthropicActor object`

        - `type: optional "anthropic_actor"`

          default: anthropic_actor

        - `email_address: optional string or null`

          format: email

      - `SystemActor object`

        Automated background processing performed by Anthropic systems, acting
        without a user or customer credential.

        - `type: optional "system_actor"`

          default: system_actor

        - `service: optional string or null`

          Name of the automated process that performed the action, when known.

      - `AgentActor object`

        An agent acting under its own identity rather than a user's.

        - `type: optional "agent_actor"`

          default: agent_actor

        - `agent_id: string`

          The agent's ID, such as "cagt_01HX...".

      - `AdminAPIKeyActor object`

        - `type: optional "admin_api_key_actor"`

          default: admin_api_key_actor

        - `admin_api_key_id: string`

        - `ip_address: string`

        - `user_agent: string`

      - `ServiceAccountActor object`

        - `type: optional "service_account_actor"`

          default: service_account_actor

        - `ip_address: string`

        - `service_account_id: string`

        - `user_agent: string`

      - `ScimDirectorySyncActor object`

        - `type: optional "scim_directory_sync_actor"`

          default: scim_directory_sync_actor

        - `directory_id: string`

        - `workos_event_id: string`

        - `idp_connection_type: optional string or null`

      - `FederatedIdentityActor object`

        A federated external workload authenticated via a verified OIDC token.

        Carries the verified issuer, subject, and audience claims from the
        presented JWT.

        - `type: optional "federated_identity_actor"`

          default: federated_identity_actor

        - `issuer: string`

        - `subject: string`

        - `audience: optional array of string`

        - `ip_address: optional string or null`

        - `user_agent: optional string or null`

      - `FederatedActor object`

        An external identity asserted by a trusted provider — a cloud-provider
        gateway or a customer-registered federation issuer — acting without an
        Anthropic-provisioned account or service account.

        - `type: optional "federated_actor"`

          default: federated_actor

        - `provider: Aws or Azure or Gcp or Oidc`

          - `Aws object`

            Asserting party: the AWS account the organization is bound to.

            - `type: optional "aws"`

              default: aws

            - `account_id: string`

            - `signed_principal: string`

              The AWS-signed ARN of the IAM principal that requested the token.

          - `Azure object`

            Asserting party: the Azure subscription the organization is bound to.

            - `type: optional "azure"`

              default: azure

            - `subscription_id: string`

          - `Gcp object`

            Asserting party: the GCP project the organization is bound to.

            - `type: optional "gcp"`

              default: gcp

            - `project_number: string`

          - `Oidc object`

            Asserting party: a customer-registered OIDC federation issuer.

            - `type: optional "oidc"`

              default: oidc

            - `issuer: optional string or null`

              The federation issuer's URL. Null when the presented credential failed verification.

        - `ip_address: optional string or null`

        - `subject: optional string or null`

          The provider's verified identifier for the caller; its form depends on the provider.

        - `user_agent: optional string or null`

      - `AttestedDeviceActor object`

        An attested mobile device authenticated via Apple App Attest.

        - `type: optional "attested_device_actor"`

          default: attested_device_actor

        - `external_client_id: string`

        - `kid_hash: string`

        - `ip_address: optional string or null`

        - `user_agent: optional string or null`

    - `claude_artifact_id: string`

      The artifact's identifier.

    - `id: optional string`

      Unique identifier for the activity e.g. 'activity_abcd1234'

    - `claude_artifact_version_id: optional string or null`

      The version of the artifact whose comments were served, when known.

    - `created_at: optional string`

      When this activity occurred.

      format: date-time

    - `organization_id: optional string or null`

      Organization ID this activity is associated with

    - `organization_uuid: optional string or null`

      Organization UUID where the activity occurred. Null when the activity is not tied to an organization (for example, login and logout events or calls to the Compliance API).

  - `ClaudeArtifactCreated object`

    An artifact was created.

    - `type: optional "claude_artifact_created"`

      default: claude_artifact_created

    - `actor: APIActor or UserActor or UnauthenticatedUserActor or 9 more`

      - `APIActor object`

        - `type: optional "api_actor"`

          default: api_actor

        - `api_key_id: string`

        - `ip_address: string`

        - `user_agent: string`

      - `UserActor object`

        - `type: optional "user_actor"`

          default: user_actor

        - `email_address: string`

          format: email

        - `ip_address: string`

        - `user_agent: string`

        - `user_id: string`

      - `UnauthenticatedUserActor object`

        - `type: optional "unauthenticated_user_actor"`

          default: unauthenticated_user_actor

        - `ip_address: string`

        - `user_agent: string`

        - `unauthenticated_email_address: optional string or null`

          format: email

      - `AnthropicActor object`

        - `type: optional "anthropic_actor"`

          default: anthropic_actor

        - `email_address: optional string or null`

          format: email

      - `SystemActor object`

        Automated background processing performed by Anthropic systems, acting
        without a user or customer credential.

        - `type: optional "system_actor"`

          default: system_actor

        - `service: optional string or null`

          Name of the automated process that performed the action, when known.

      - `AgentActor object`

        An agent acting under its own identity rather than a user's.

        - `type: optional "agent_actor"`

          default: agent_actor

        - `agent_id: string`

          The agent's ID, such as "cagt_01HX...".

      - `AdminAPIKeyActor object`

        - `type: optional "admin_api_key_actor"`

          default: admin_api_key_actor

        - `admin_api_key_id: string`

        - `ip_address: string`

        - `user_agent: string`

      - `ServiceAccountActor object`

        - `type: optional "service_account_actor"`

          default: service_account_actor

        - `ip_address: string`

        - `service_account_id: string`

        - `user_agent: string`

      - `ScimDirectorySyncActor object`

        - `type: optional "scim_directory_sync_actor"`

          default: scim_directory_sync_actor

        - `directory_id: string`

        - `workos_event_id: string`

        - `idp_connection_type: optional string or null`

      - `FederatedIdentityActor object`

        A federated external workload authenticated via a verified OIDC token.

        Carries the verified issuer, subject, and audience claims from the
        presented JWT.

        - `type: optional "federated_identity_actor"`

          default: federated_identity_actor

        - `issuer: string`

        - `subject: string`

        - `audience: optional array of string`

        - `ip_address: optional string or null`

        - `user_agent: optional string or null`

      - `FederatedActor object`

        An external identity asserted by a trusted provider — a cloud-provider
        gateway or a customer-registered federation issuer — acting without an
        Anthropic-provisioned account or service account.

        - `type: optional "federated_actor"`

          default: federated_actor

        - `provider: Aws or Azure or Gcp or Oidc`

          - `Aws object`

            Asserting party: the AWS account the organization is bound to.

            - `type: optional "aws"`

              default: aws

            - `account_id: string`

            - `signed_principal: string`

              The AWS-signed ARN of the IAM principal that requested the token.

          - `Azure object`

            Asserting party: the Azure subscription the organization is bound to.

            - `type: optional "azure"`

              default: azure

            - `subscription_id: string`

          - `Gcp object`

            Asserting party: the GCP project the organization is bound to.

            - `type: optional "gcp"`

              default: gcp

            - `project_number: string`

          - `Oidc object`

            Asserting party: a customer-registered OIDC federation issuer.

            - `type: optional "oidc"`

              default: oidc

            - `issuer: optional string or null`

              The federation issuer's URL. Null when the presented credential failed verification.

        - `ip_address: optional string or null`

        - `subject: optional string or null`

          The provider's verified identifier for the caller; its form depends on the provider.

        - `user_agent: optional string or null`

      - `AttestedDeviceActor object`

        An attested mobile device authenticated via Apple App Attest.

        - `type: optional "attested_device_actor"`

          default: attested_device_actor

        - `external_client_id: string`

        - `kid_hash: string`

        - `ip_address: optional string or null`

        - `user_agent: optional string or null`

    - `claude_artifact_id: string`

      Tagged ID of the artifact that was created, e.g. "claude_artifact_01HX...".

    - `id: optional string`

      Unique identifier for the activity e.g. 'activity_abcd1234'

    - `created_at: optional string`

      When this activity occurred.

      format: date-time

    - `organization_id: optional string or null`

      Organization ID this activity is associated with

    - `organization_uuid: optional string or null`

      Organization UUID where the activity occurred. Null when the activity is not tied to an organization (for example, login and logout events or calls to the Compliance API).

  - `ClaudePublishedArtifactDeleted object`

    A published artifact was deleted or unpublished — by its creator, by an organization admin, through the Compliance API, or by Anthropic (for example, when it was removed for a policy violation); one artifact can have more than one of these activities, such as when its deletion is retried.

    - `type: optional "claude_published_artifact_deleted"`

      default: claude_published_artifact_deleted

    - `actor: APIActor or UserActor or UnauthenticatedUserActor or 9 more`

      - `APIActor object`

        - `type: optional "api_actor"`

          default: api_actor

        - `api_key_id: string`

        - `ip_address: string`

        - `user_agent: string`

      - `UserActor object`

        - `type: optional "user_actor"`

          default: user_actor

        - `email_address: string`

          format: email

        - `ip_address: string`

        - `user_agent: string`

        - `user_id: string`

      - `UnauthenticatedUserActor object`

        - `type: optional "unauthenticated_user_actor"`

          default: unauthenticated_user_actor

        - `ip_address: string`

        - `user_agent: string`

        - `unauthenticated_email_address: optional string or null`

          format: email

      - `AnthropicActor object`

        - `type: optional "anthropic_actor"`

          default: anthropic_actor

        - `email_address: optional string or null`

          format: email

      - `SystemActor object`

        Automated background processing performed by Anthropic systems, acting
        without a user or customer credential.

        - `type: optional "system_actor"`

          default: system_actor

        - `service: optional string or null`

          Name of the automated process that performed the action, when known.

      - `AgentActor object`

        An agent acting under its own identity rather than a user's.

        - `type: optional "agent_actor"`

          default: agent_actor

        - `agent_id: string`

          The agent's ID, such as "cagt_01HX...".

      - `AdminAPIKeyActor object`

        - `type: optional "admin_api_key_actor"`

          default: admin_api_key_actor

        - `admin_api_key_id: string`

        - `ip_address: string`

        - `user_agent: string`

      - `ServiceAccountActor object`

        - `type: optional "service_account_actor"`

          default: service_account_actor

        - `ip_address: string`

        - `service_account_id: string`

        - `user_agent: string`

      - `ScimDirectorySyncActor object`

        - `type: optional "scim_directory_sync_actor"`

          default: scim_directory_sync_actor

        - `directory_id: string`

        - `workos_event_id: string`

        - `idp_connection_type: optional string or null`

      - `FederatedIdentityActor object`

        A federated external workload authenticated via a verified OIDC token.

        Carries the verified issuer, subject, and audience claims from the
        presented JWT.

        - `type: optional "federated_identity_actor"`

          default: federated_identity_actor

        - `issuer: string`

        - `subject: string`

        - `audience: optional array of string`

        - `ip_address: optional string or null`

        - `user_agent: optional string or null`

      - `FederatedActor object`

        An external identity asserted by a trusted provider — a cloud-provider
        gateway or a customer-registered federation issuer — acting without an
        Anthropic-provisioned account or service account.

        - `type: optional "federated_actor"`

          default: federated_actor

        - `provider: Aws or Azure or Gcp or Oidc`

          - `Aws object`

            Asserting party: the AWS account the organization is bound to.

            - `type: optional "aws"`

              default: aws

            - `account_id: string`

            - `signed_principal: string`

              The AWS-signed ARN of the IAM principal that requested the token.

          - `Azure object`

            Asserting party: the Azure subscription the organization is bound to.

            - `type: optional "azure"`

              default: azure

            - `subscription_id: string`

          - `Gcp object`

            Asserting party: the GCP project the organization is bound to.

            - `type: optional "gcp"`

              default: gcp

            - `project_number: string`

          - `Oidc object`

            Asserting party: a customer-registered OIDC federation issuer.

            - `type: optional "oidc"`

              default: oidc

            - `issuer: optional string or null`

              The federation issuer's URL. Null when the presented credential failed verification.

        - `ip_address: optional string or null`

        - `subject: optional string or null`

          The provider's verified identifier for the caller; its form depends on the provider.

        - `user_agent: optional string or null`

      - `AttestedDeviceActor object`

        An attested mobile device authenticated via Apple App Attest.

        - `type: optional "attested_device_actor"`

          default: attested_device_actor

        - `external_client_id: string`

        - `kid_hash: string`

        - `ip_address: optional string or null`

        - `user_agent: optional string or null`

    - `claude_published_artifact_id: string`

      The published artifact's identifier.

    - `id: optional string`

      Unique identifier for the activity e.g. 'activity_abcd1234'

    - `created_at: optional string`

      When this activity occurred.

      format: date-time

    - `organization_id: optional string or null`

      Organization ID this activity is associated with

    - `organization_uuid: optional string or null`

      Organization UUID where the activity occurred. Null when the activity is not tied to an organization (for example, login and logout events or calls to the Compliance API).

  - `ClaudeArtifactPublished object`

    A new version of an artifact was published — for an artifact created in a chat this is the action that made it publicly viewable; for an artifact created outside a chat it is recorded when the artifact is saved, including saves of private artifacts and, for some artifacts, edits to stored content that make no new version, except that such edits, and automatic saves made while a person keeps editing, may be recorded periodically for that person rather than once per save; changes to who can access the artifact are recorded separately as claude_artifact_sharing_updated.

    - `type: optional "claude_artifact_published"`

      default: claude_artifact_published

    - `actor: APIActor or UserActor or UnauthenticatedUserActor or 9 more`

      - `APIActor object`

        - `type: optional "api_actor"`

          default: api_actor

        - `api_key_id: string`

        - `ip_address: string`

        - `user_agent: string`

      - `UserActor object`

        - `type: optional "user_actor"`

          default: user_actor

        - `email_address: string`

          format: email

        - `ip_address: string`

        - `user_agent: string`

        - `user_id: string`

      - `UnauthenticatedUserActor object`

        - `type: optional "unauthenticated_user_actor"`

          default: unauthenticated_user_actor

        - `ip_address: string`

        - `user_agent: string`

        - `unauthenticated_email_address: optional string or null`

          format: email

      - `AnthropicActor object`

        - `type: optional "anthropic_actor"`

          default: anthropic_actor

        - `email_address: optional string or null`

          format: email

      - `SystemActor object`

        Automated background processing performed by Anthropic systems, acting
        without a user or customer credential.

        - `type: optional "system_actor"`

          default: system_actor

        - `service: optional string or null`

          Name of the automated process that performed the action, when known.

      - `AgentActor object`

        An agent acting under its own identity rather than a user's.

        - `type: optional "agent_actor"`

          default: agent_actor

        - `agent_id: string`

          The agent's ID, such as "cagt_01HX...".

      - `AdminAPIKeyActor object`

        - `type: optional "admin_api_key_actor"`

          default: admin_api_key_actor

        - `admin_api_key_id: string`

        - `ip_address: string`

        - `user_agent: string`

      - `ServiceAccountActor object`

        - `type: optional "service_account_actor"`

          default: service_account_actor

        - `ip_address: string`

        - `service_account_id: string`

        - `user_agent: string`

      - `ScimDirectorySyncActor object`

        - `type: optional "scim_directory_sync_actor"`

          default: scim_directory_sync_actor

        - `directory_id: string`

        - `workos_event_id: string`

        - `idp_connection_type: optional string or null`

      - `FederatedIdentityActor object`

        A federated external workload authenticated via a verified OIDC token.

        Carries the verified issuer, subject, and audience claims from the
        presented JWT.

        - `type: optional "federated_identity_actor"`

          default: federated_identity_actor

        - `issuer: string`

        - `subject: string`

        - `audience: optional array of string`

        - `ip_address: optional string or null`

        - `user_agent: optional string or null`

      - `FederatedActor object`

        An external identity asserted by a trusted provider — a cloud-provider
        gateway or a customer-registered federation issuer — acting without an
        Anthropic-provisioned account or service account.

        - `type: optional "federated_actor"`

          default: federated_actor

        - `provider: Aws or Azure or Gcp or Oidc`

          - `Aws object`

            Asserting party: the AWS account the organization is bound to.

            - `type: optional "aws"`

              default: aws

            - `account_id: string`

            - `signed_principal: string`

              The AWS-signed ARN of the IAM principal that requested the token.

          - `Azure object`

            Asserting party: the Azure subscription the organization is bound to.

            - `type: optional "azure"`

              default: azure

            - `subscription_id: string`

          - `Gcp object`

            Asserting party: the GCP project the organization is bound to.

            - `type: optional "gcp"`

              default: gcp

            - `project_number: string`

          - `Oidc object`

            Asserting party: a customer-registered OIDC federation issuer.

            - `type: optional "oidc"`

              default: oidc

            - `issuer: optional string or null`

              The federation issuer's URL. Null when the presented credential failed verification.

        - `ip_address: optional string or null`

        - `subject: optional string or null`

          The provider's verified identifier for the caller; its form depends on the provider.

        - `user_agent: optional string or null`

      - `AttestedDeviceActor object`

        An attested mobile device authenticated via Apple App Attest.

        - `type: optional "attested_device_actor"`

          default: attested_device_actor

        - `external_client_id: string`

        - `kid_hash: string`

        - `ip_address: optional string or null`

        - `user_agent: optional string or null`

    - `artifact_type: string`

      Artifact type (code, html, react, etc.)

    - `claude_published_artifact_id: string`

      The published artifact's identifier.

    - `id: optional string`

      Unique identifier for the activity e.g. 'activity_abcd1234'

    - `actor_outside_organization: optional boolean or null`

      True when the person who published belongs to a different organization than the artifact's owner organization, such as someone invited by email who accepted editor access. Absent on older events; treat absence as false.

    - `claude_artifact_version_id: optional string or null`

      The version identifier recorded as live by this publish.

    - `created_at: optional string`

      When this activity occurred.

      format: date-time

    - `description: optional string or null`

      No longer populated: the gallery-card description supplied at publish time is intentionally omitted from this feed.

    - `is_redeploy: optional boolean or null`

      True when the publish updated an existing artifact; false when the publish created the artifact.

    - `organization_id: optional string or null`

      Organization ID this activity is associated with

    - `organization_uuid: optional string or null`

      Organization UUID where the activity occurred. Null when the activity is not tied to an organization (for example, login and logout events or calls to the Compliance API).

    - `title: string`

      **Deprecated**

      No longer populated. For Code Artifacts (`claude_published_artifact_id` starts with `cart_`), find that artifact in List Code Artifacts: the title is the `name` of its `versions` entry whose `id` equals `claude_artifact_version_id`, while that version is still retained (a `name` equal to the version id means the title is no longer kept). For other artifacts, look up `claude_artifact_version_id` with Get artifact metadata. That id is absent when the publish isn't linked to an artifact version, and neither lookup works once the artifact is deleted.

  - `ClaudeArtifactSharingUpdated object`

    An artifact's sharing settings were updated.

    - `type: optional "claude_artifact_sharing_updated"`

      default: claude_artifact_sharing_updated

    - `actor: APIActor or UserActor or UnauthenticatedUserActor or 9 more`

      - `APIActor object`

        - `type: optional "api_actor"`

          default: api_actor

        - `api_key_id: string`

        - `ip_address: string`

        - `user_agent: string`

      - `UserActor object`

        - `type: optional "user_actor"`

          default: user_actor

        - `email_address: string`

          format: email

        - `ip_address: string`

        - `user_agent: string`

        - `user_id: string`

      - `UnauthenticatedUserActor object`

        - `type: optional "unauthenticated_user_actor"`

          default: unauthenticated_user_actor

        - `ip_address: string`

        - `user_agent: string`

        - `unauthenticated_email_address: optional string or null`

          format: email

      - `AnthropicActor object`

        - `type: optional "anthropic_actor"`

          default: anthropic_actor

        - `email_address: optional string or null`

          format: email

      - `SystemActor object`

        Automated background processing performed by Anthropic systems, acting
        without a user or customer credential.

        - `type: optional "system_actor"`

          default: system_actor

        - `service: optional string or null`

          Name of the automated process that performed the action, when known.

      - `AgentActor object`

        An agent acting under its own identity rather than a user's.

        - `type: optional "agent_actor"`

          default: agent_actor

        - `agent_id: string`

          The agent's ID, such as "cagt_01HX...".

      - `AdminAPIKeyActor object`

        - `type: optional "admin_api_key_actor"`

          default: admin_api_key_actor

        - `admin_api_key_id: string`

        - `ip_address: string`

        - `user_agent: string`

      - `ServiceAccountActor object`

        - `type: optional "service_account_actor"`

          default: service_account_actor

        - `ip_address: string`

        - `service_account_id: string`

        - `user_agent: string`

      - `ScimDirectorySyncActor object`

        - `type: optional "scim_directory_sync_actor"`

          default: scim_directory_sync_actor

        - `directory_id: string`

        - `workos_event_id: string`

        - `idp_connection_type: optional string or null`

      - `FederatedIdentityActor object`

        A federated external workload authenticated via a verified OIDC token.

        Carries the verified issuer, subject, and audience claims from the
        presented JWT.

        - `type: optional "federated_identity_actor"`

          default: federated_identity_actor

        - `issuer: string`

        - `subject: string`

        - `audience: optional array of string`

        - `ip_address: optional string or null`

        - `user_agent: optional string or null`

      - `FederatedActor object`

        An external identity asserted by a trusted provider — a cloud-provider
        gateway or a customer-registered federation issuer — acting without an
        Anthropic-provisioned account or service account.

        - `type: optional "federated_actor"`

          default: federated_actor

        - `provider: Aws or Azure or Gcp or Oidc`

          - `Aws object`

            Asserting party: the AWS account the organization is bound to.

            - `type: optional "aws"`

              default: aws

            - `account_id: string`

            - `signed_principal: string`

              The AWS-signed ARN of the IAM principal that requested the token.

          - `Azure object`

            Asserting party: the Azure subscription the organization is bound to.

            - `type: optional "azure"`

              default: azure

            - `subscription_id: string`

          - `Gcp object`

            Asserting party: the GCP project the organization is bound to.

            - `type: optional "gcp"`

              default: gcp

            - `project_number: string`

          - `Oidc object`

            Asserting party: a customer-registered OIDC federation issuer.

            - `type: optional "oidc"`

              default: oidc

            - `issuer: optional string or null`

              The federation issuer's URL. Null when the presented credential failed verification.

        - `ip_address: optional string or null`

        - `subject: optional string or null`

          The provider's verified identifier for the caller; its form depends on the provider.

        - `user_agent: optional string or null`

      - `AttestedDeviceActor object`

        An attested mobile device authenticated via Apple App Attest.

        - `type: optional "attested_device_actor"`

          default: attested_device_actor

        - `external_client_id: string`

        - `kid_hash: string`

        - `ip_address: optional string or null`

        - `user_agent: optional string or null`

    - `audience: array of Organization or Users or AnyoneWithLink`

      The artifact's own sharing audience after the change. If empty, the artifact itself is not shared with named users, its organization or anyone with the link, but people can still have access in other ways, such as through a folder it is in or a folder above that one. Changes people make to a folder's sharing are recorded as `role_assignment_granted` and `role_assignment_revoked` activities on the folder, and moves as `claude_artifact_moved` and `claude_artifact_folder_moved`.

      - `Organization object`

        Sharing audience: visible to the owning organization.

        - `type: optional "organization"`

          default: organization

      - `Users object`

        Sharing audience: visible to an explicit allowlist of users.

        - `type: optional "users"`

          default: users

      - `AnyoneWithLink object`

        Sharing audience: anyone with the link, including anonymous viewers (an artifact shared to the open internet).

        - `type: optional "anyone_with_link"`

          default: anyone_with_link

    - `claude_artifact_id: string`

      The artifact's identifier.

    - `claude_artifact_version_id: string`

      The artifact version's identifier.

    - `id: optional string`

      Unique identifier for the activity e.g. 'activity_abcd1234'

    - `created_at: optional string`

      When this activity occurred.

      format: date-time

    - `new_mode: optional string or null`

      The read-axis sharing mode after the change: `owner`, `users`, `org`, or `public` (anyone on the internet).

    - `new_user_count: optional number or null`

      The number of accounts on the explicit read allowlist after the change. Only meaningful when `new_mode` is `users`.

    - `new_write_mode: optional string or null`

      The write-axis sharing mode after the change: `owner`, `users`, or `org`.

    - `new_write_user_count: optional number or null`

      The number of accounts on the explicit write allowlist after the change. Only meaningful when `new_write_mode` is `users`.

    - `organization_id: optional string or null`

      Organization ID this activity is associated with

    - `organization_uuid: optional string or null`

      Organization UUID where the activity occurred. Null when the activity is not tied to an organization (for example, login and logout events or calls to the Compliance API).

    - `previous_mode: optional string or null`

      The read-axis sharing mode before the change: `owner`, `users`, `org`, or `public` (anyone on the internet).

    - `previous_read_agent_ids: optional array of string`

      The Claude agents (`cagt_…` identifiers) whose channel held view access to the artifact before the change. Empty when none.

    - `previous_read_group_ids: optional array of string`

      The admin-managed groups (`rbac_group_…` identifiers) whose members held view access to the artifact before the change. Edit access implies view access, so every `previous_write_group_ids` entry also appears here. Empty when none.

    - `previous_user_count: optional number or null`

      The number of accounts on the explicit read allowlist before the change. Only meaningful when `previous_mode` is `users`.

    - `previous_write_agent_ids: optional array of string`

      The Claude agents (`cagt_…` identifiers) whose channel held edit access to the artifact before the change. Empty when none.

    - `previous_write_group_ids: optional array of string`

      The admin-managed groups (`rbac_group_…` identifiers) whose members held edit access to the artifact before the change. Empty when none.

    - `previous_write_mode: optional string or null`

      The write-axis sharing mode before the change: `owner`, `users`, or `org`.

    - `previous_write_user_count: optional number or null`

      The number of accounts on the explicit write allowlist before the change. Only meaningful when `previous_write_mode` is `users`.

    - `read_agent_ids: optional array of string`

      The Claude agents (`cagt_…` identifiers) whose channel holds view access to the artifact after the change. Reflects the standing grants, so it is populated on every sharing update for an artifact shared with agents, not only when an agent grant changed. Empty when none.

    - `read_group_ids: optional array of string`

      The admin-managed groups (`rbac_group_…` identifiers) whose members hold view access to the artifact after the change (including every `write_group_ids` entry). Reflects the standing grants, so it is populated on every sharing update for an artifact shared with groups, not only when a group grant changed. Empty when none.

    - `write_agent_ids: optional array of string`

      The Claude agents (`cagt_…` identifiers) whose channel holds edit access to the artifact after the change. Reflects the standing grants, so it is populated on every sharing update for an artifact shared with agents, not only when an agent grant changed. Empty when none.

    - `write_group_ids: optional array of string`

      The admin-managed groups (`rbac_group_…` identifiers) whose members hold edit access to the artifact after the change. Reflects the standing grants, like `read_group_ids`. Empty when none.

  - `ClaudeArtifactViewed object`

    An artifact was viewed.

    - `type: optional "claude_artifact_viewed"`

      default: claude_artifact_viewed

    - `actor: APIActor or UserActor or UnauthenticatedUserActor or 9 more`

      - `APIActor object`

        - `type: optional "api_actor"`

          default: api_actor

        - `api_key_id: string`

        - `ip_address: string`

        - `user_agent: string`

      - `UserActor object`

        - `type: optional "user_actor"`

          default: user_actor

        - `email_address: string`

          format: email

        - `ip_address: string`

        - `user_agent: string`

        - `user_id: string`

      - `UnauthenticatedUserActor object`

        - `type: optional "unauthenticated_user_actor"`

          default: unauthenticated_user_actor

        - `ip_address: string`

        - `user_agent: string`

        - `unauthenticated_email_address: optional string or null`

          format: email

      - `AnthropicActor object`

        - `type: optional "anthropic_actor"`

          default: anthropic_actor

        - `email_address: optional string or null`

          format: email

      - `SystemActor object`

        Automated background processing performed by Anthropic systems, acting
        without a user or customer credential.

        - `type: optional "system_actor"`

          default: system_actor

        - `service: optional string or null`

          Name of the automated process that performed the action, when known.

      - `AgentActor object`

        An agent acting under its own identity rather than a user's.

        - `type: optional "agent_actor"`

          default: agent_actor

        - `agent_id: string`

          The agent's ID, such as "cagt_01HX...".

      - `AdminAPIKeyActor object`

        - `type: optional "admin_api_key_actor"`

          default: admin_api_key_actor

        - `admin_api_key_id: string`

        - `ip_address: string`

        - `user_agent: string`

      - `ServiceAccountActor object`

        - `type: optional "service_account_actor"`

          default: service_account_actor

        - `ip_address: string`

        - `service_account_id: string`

        - `user_agent: string`

      - `ScimDirectorySyncActor object`

        - `type: optional "scim_directory_sync_actor"`

          default: scim_directory_sync_actor

        - `directory_id: string`

        - `workos_event_id: string`

        - `idp_connection_type: optional string or null`

      - `FederatedIdentityActor object`

        A federated external workload authenticated via a verified OIDC token.

        Carries the verified issuer, subject, and audience claims from the
        presented JWT.

        - `type: optional "federated_identity_actor"`

          default: federated_identity_actor

        - `issuer: string`

        - `subject: string`

        - `audience: optional array of string`

        - `ip_address: optional string or null`

        - `user_agent: optional string or null`

      - `FederatedActor object`

        An external identity asserted by a trusted provider — a cloud-provider
        gateway or a customer-registered federation issuer — acting without an
        Anthropic-provisioned account or service account.

        - `type: optional "federated_actor"`

          default: federated_actor

        - `provider: Aws or Azure or Gcp or Oidc`

          - `Aws object`

            Asserting party: the AWS account the organization is bound to.

            - `type: optional "aws"`

              default: aws

            - `account_id: string`

            - `signed_principal: string`

              The AWS-signed ARN of the IAM principal that requested the token.

          - `Azure object`

            Asserting party: the Azure subscription the organization is bound to.

            - `type: optional "azure"`

              default: azure

            - `subscription_id: string`

          - `Gcp object`

            Asserting party: the GCP project the organization is bound to.

            - `type: optional "gcp"`

              default: gcp

            - `project_number: string`

          - `Oidc object`

            Asserting party: a customer-registered OIDC federation issuer.

            - `type: optional "oidc"`

              default: oidc

            - `issuer: optional string or null`

              The federation issuer's URL. Null when the presented credential failed verification.

        - `ip_address: optional string or null`

        - `subject: optional string or null`

          The provider's verified identifier for the caller; its form depends on the provider.

        - `user_agent: optional string or null`

      - `AttestedDeviceActor object`

        An attested mobile device authenticated via Apple App Attest.

        - `type: optional "attested_device_actor"`

          default: attested_device_actor

        - `external_client_id: string`

        - `kid_hash: string`

        - `ip_address: optional string or null`

        - `user_agent: optional string or null`

    - `claude_artifact_id: string`

      The artifact's identifier.

    - `id: optional string`

      Unique identifier for the activity e.g. 'activity_abcd1234'

    - `claude_artifact_version_id: optional string or null`

      The version of the artifact the user was served, when known.

    - `created_at: optional string`

      When this activity occurred.

      format: date-time

    - `organization_id: optional string or null`

      Organization ID this activity is associated with

    - `organization_uuid: optional string or null`

      Organization UUID where the activity occurred. Null when the activity is not tied to an organization (for example, login and logout events or calls to the Compliance API).

  - `AuditLogExportAccessed object`

    Audit log export file was accessed/downloaded via signed URL.

    - `type: optional "audit_log_export_accessed"`

      default: audit_log_export_accessed

    - `actor: APIActor or UserActor or UnauthenticatedUserActor or 9 more`

      - `APIActor object`

        - `type: optional "api_actor"`

          default: api_actor

        - `api_key_id: string`

        - `ip_address: string`

        - `user_agent: string`

      - `UserActor object`

        - `type: optional "user_actor"`

          default: user_actor

        - `email_address: string`

          format: email

        - `ip_address: string`

        - `user_agent: string`

        - `user_id: string`

      - `UnauthenticatedUserActor object`

        - `type: optional "unauthenticated_user_actor"`

          default: unauthenticated_user_actor

        - `ip_address: string`

        - `user_agent: string`

        - `unauthenticated_email_address: optional string or null`

          format: email

      - `AnthropicActor object`

        - `type: optional "anthropic_actor"`

          default: anthropic_actor

        - `email_address: optional string or null`

          format: email

      - `SystemActor object`

        Automated background processing performed by Anthropic systems, acting
        without a user or customer credential.

        - `type: optional "system_actor"`

          default: system_actor

        - `service: optional string or null`

          Name of the automated process that performed the action, when known.

      - `AgentActor object`

        An agent acting under its own identity rather than a user's.

        - `type: optional "agent_actor"`

          default: agent_actor

        - `agent_id: string`

          The agent's ID, such as "cagt_01HX...".

      - `AdminAPIKeyActor object`

        - `type: optional "admin_api_key_actor"`

          default: admin_api_key_actor

        - `admin_api_key_id: string`

        - `ip_address: string`

        - `user_agent: string`

      - `ServiceAccountActor object`

        - `type: optional "service_account_actor"`

          default: service_account_actor

        - `ip_address: string`

        - `service_account_id: string`

        - `user_agent: string`

      - `ScimDirectorySyncActor object`

        - `type: optional "scim_directory_sync_actor"`

          default: scim_directory_sync_actor

        - `directory_id: string`

        - `workos_event_id: string`

        - `idp_connection_type: optional string or null`

      - `FederatedIdentityActor object`

        A federated external workload authenticated via a verified OIDC token.

        Carries the verified issuer, subject, and audience claims from the
        presented JWT.

        - `type: optional "federated_identity_actor"`

          default: federated_identity_actor

        - `issuer: string`

        - `subject: string`

        - `audience: optional array of string`

        - `ip_address: optional string or null`

        - `user_agent: optional string or null`

      - `FederatedActor object`

        An external identity asserted by a trusted provider — a cloud-provider
        gateway or a customer-registered federation issuer — acting without an
        Anthropic-provisioned account or service account.

        - `type: optional "federated_actor"`

          default: federated_actor

        - `provider: Aws or Azure or Gcp or Oidc`

          - `Aws object`

            Asserting party: the AWS account the organization is bound to.

            - `type: optional "aws"`

              default: aws

            - `account_id: string`

            - `signed_principal: string`

              The AWS-signed ARN of the IAM principal that requested the token.

          - `Azure object`

            Asserting party: the Azure subscription the organization is bound to.

            - `type: optional "azure"`

              default: azure

            - `subscription_id: string`

          - `Gcp object`

            Asserting party: the GCP project the organization is bound to.

            - `type: optional "gcp"`

              default: gcp

            - `project_number: string`

          - `Oidc object`

            Asserting party: a customer-registered OIDC federation issuer.

            - `type: optional "oidc"`

              default: oidc

            - `issuer: optional string or null`

              The federation issuer's URL. Null when the presented credential failed verification.

        - `ip_address: optional string or null`

        - `subject: optional string or null`

          The provider's verified identifier for the caller; its form depends on the provider.

        - `user_agent: optional string or null`

      - `AttestedDeviceActor object`

        An attested mobile device authenticated via Apple App Attest.

        - `type: optional "attested_device_actor"`

          default: attested_device_actor

        - `external_client_id: string`

        - `kid_hash: string`

        - `ip_address: optional string or null`

        - `user_agent: optional string or null`

    - `id: optional string`

      Unique identifier for the activity e.g. 'activity_abcd1234'

    - `created_at: optional string`

      When this activity occurred.

      format: date-time

    - `organization_id: optional string or null`

      Organization ID this activity is associated with

    - `organization_uuid: optional string or null`

      Organization UUID where the activity occurred. Null when the activity is not tied to an organization (for example, login and logout events or calls to the Compliance API).

  - `AuditLogExportStarted object`

    Audit log export was initiated.

    - `type: optional "audit_log_export_started"`

      default: audit_log_export_started

    - `actor: APIActor or UserActor or UnauthenticatedUserActor or 9 more`

      - `APIActor object`

        - `type: optional "api_actor"`

          default: api_actor

        - `api_key_id: string`

        - `ip_address: string`

        - `user_agent: string`

      - `UserActor object`

        - `type: optional "user_actor"`

          default: user_actor

        - `email_address: string`

          format: email

        - `ip_address: string`

        - `user_agent: string`

        - `user_id: string`

      - `UnauthenticatedUserActor object`

        - `type: optional "unauthenticated_user_actor"`

          default: unauthenticated_user_actor

        - `ip_address: string`

        - `user_agent: string`

        - `unauthenticated_email_address: optional string or null`

          format: email

      - `AnthropicActor object`

        - `type: optional "anthropic_actor"`

          default: anthropic_actor

        - `email_address: optional string or null`

          format: email

      - `SystemActor object`

        Automated background processing performed by Anthropic systems, acting
        without a user or customer credential.

        - `type: optional "system_actor"`

          default: system_actor

        - `service: optional string or null`

          Name of the automated process that performed the action, when known.

      - `AgentActor object`

        An agent acting under its own identity rather than a user's.

        - `type: optional "agent_actor"`

          default: agent_actor

        - `agent_id: string`

          The agent's ID, such as "cagt_01HX...".

      - `AdminAPIKeyActor object`

        - `type: optional "admin_api_key_actor"`

          default: admin_api_key_actor

        - `admin_api_key_id: string`

        - `ip_address: string`

        - `user_agent: string`

      - `ServiceAccountActor object`

        - `type: optional "service_account_actor"`

          default: service_account_actor

        - `ip_address: string`

        - `service_account_id: string`

        - `user_agent: string`

      - `ScimDirectorySyncActor object`

        - `type: optional "scim_directory_sync_actor"`

          default: scim_directory_sync_actor

        - `directory_id: string`

        - `workos_event_id: string`

        - `idp_connection_type: optional string or null`

      - `FederatedIdentityActor object`

        A federated external workload authenticated via a verified OIDC token.

        Carries the verified issuer, subject, and audience claims from the
        presented JWT.

        - `type: optional "federated_identity_actor"`

          default: federated_identity_actor

        - `issuer: string`

        - `subject: string`

        - `audience: optional array of string`

        - `ip_address: optional string or null`

        - `user_agent: optional string or null`

      - `FederatedActor object`

        An external identity asserted by a trusted provider — a cloud-provider
        gateway or a customer-registered federation issuer — acting without an
        Anthropic-provisioned account or service account.

        - `type: optional "federated_actor"`

          default: federated_actor

        - `provider: Aws or Azure or Gcp or Oidc`

          - `Aws object`

            Asserting party: the AWS account the organization is bound to.

            - `type: optional "aws"`

              default: aws

            - `account_id: string`

            - `signed_principal: string`

              The AWS-signed ARN of the IAM principal that requested the token.

          - `Azure object`

            Asserting party: the Azure subscription the organization is bound to.

            - `type: optional "azure"`

              default: azure

            - `subscription_id: string`

          - `Gcp object`

            Asserting party: the GCP project the organization is bound to.

            - `type: optional "gcp"`

              default: gcp

            - `project_number: string`

          - `Oidc object`

            Asserting party: a customer-registered OIDC federation issuer.

            - `type: optional "oidc"`

              default: oidc

            - `issuer: optional string or null`

              The federation issuer's URL. Null when the presented credential failed verification.

        - `ip_address: optional string or null`

        - `subject: optional string or null`

          The provider's verified identifier for the caller; its form depends on the provider.

        - `user_agent: optional string or null`

      - `AttestedDeviceActor object`

        An attested mobile device authenticated via Apple App Attest.

        - `type: optional "attested_device_actor"`

          default: attested_device_actor

        - `external_client_id: string`

        - `kid_hash: string`

        - `ip_address: optional string or null`

        - `user_agent: optional string or null`

    - `id: optional string`

      Unique identifier for the activity e.g. 'activity_abcd1234'

    - `created_at: optional string`

      When this activity occurred.

      format: date-time

    - `from_date: optional string or null`

      Start date of the export range

    - `organization_id: optional string or null`

      Organization ID this activity is associated with

    - `organization_uuid: optional string or null`

      Organization UUID where the activity occurred. Null when the activity is not tied to an organization (for example, login and logout events or calls to the Compliance API).

    - `to_date: optional string or null`

      End date of the export range

  - `BillingDetailUpdated object`

    One of the organization's billing details was changed (a value was set or removed, or a change Anthropic proposed was accepted or declined); the value itself is not included.

    - `type: optional "billing_detail_updated"`

      default: billing_detail_updated

    - `action: "proposal_accepted" or "proposal_declined" or "removed" or 2 more`

      What the member did to it.

      - `"proposal_accepted"`

      - `"proposal_declined"`

      - `"removed"`

      - `"set"`

      - `"unspecified"`

    - `actor: APIActor or UserActor or UnauthenticatedUserActor or 9 more`

      - `APIActor object`

        - `type: optional "api_actor"`

          default: api_actor

        - `api_key_id: string`

        - `ip_address: string`

        - `user_agent: string`

      - `UserActor object`

        - `type: optional "user_actor"`

          default: user_actor

        - `email_address: string`

          format: email

        - `ip_address: string`

        - `user_agent: string`

        - `user_id: string`

      - `UnauthenticatedUserActor object`

        - `type: optional "unauthenticated_user_actor"`

          default: unauthenticated_user_actor

        - `ip_address: string`

        - `user_agent: string`

        - `unauthenticated_email_address: optional string or null`

          format: email

      - `AnthropicActor object`

        - `type: optional "anthropic_actor"`

          default: anthropic_actor

        - `email_address: optional string or null`

          format: email

      - `SystemActor object`

        Automated background processing performed by Anthropic systems, acting
        without a user or customer credential.

        - `type: optional "system_actor"`

          default: system_actor

        - `service: optional string or null`

          Name of the automated process that performed the action, when known.

      - `AgentActor object`

        An agent acting under its own identity rather than a user's.

        - `type: optional "agent_actor"`

          default: agent_actor

        - `agent_id: string`

          The agent's ID, such as "cagt_01HX...".

      - `AdminAPIKeyActor object`

        - `type: optional "admin_api_key_actor"`

          default: admin_api_key_actor

        - `admin_api_key_id: string`

        - `ip_address: string`

        - `user_agent: string`

      - `ServiceAccountActor object`

        - `type: optional "service_account_actor"`

          default: service_account_actor

        - `ip_address: string`

        - `service_account_id: string`

        - `user_agent: string`

      - `ScimDirectorySyncActor object`

        - `type: optional "scim_directory_sync_actor"`

          default: scim_directory_sync_actor

        - `directory_id: string`

        - `workos_event_id: string`

        - `idp_connection_type: optional string or null`

      - `FederatedIdentityActor object`

        A federated external workload authenticated via a verified OIDC token.

        Carries the verified issuer, subject, and audience claims from the
        presented JWT.

        - `type: optional "federated_identity_actor"`

          default: federated_identity_actor

        - `issuer: string`

        - `subject: string`

        - `audience: optional array of string`

        - `ip_address: optional string or null`

        - `user_agent: optional string or null`

      - `FederatedActor object`

        An external identity asserted by a trusted provider — a cloud-provider
        gateway or a customer-registered federation issuer — acting without an
        Anthropic-provisioned account or service account.

        - `type: optional "federated_actor"`

          default: federated_actor

        - `provider: Aws or Azure or Gcp or Oidc`

          - `Aws object`

            Asserting party: the AWS account the organization is bound to.

            - `type: optional "aws"`

              default: aws

            - `account_id: string`

            - `signed_principal: string`

              The AWS-signed ARN of the IAM principal that requested the token.

          - `Azure object`

            Asserting party: the Azure subscription the organization is bound to.

            - `type: optional "azure"`

              default: azure

            - `subscription_id: string`

          - `Gcp object`

            Asserting party: the GCP project the organization is bound to.

            - `type: optional "gcp"`

              default: gcp

            - `project_number: string`

          - `Oidc object`

            Asserting party: a customer-registered OIDC federation issuer.

            - `type: optional "oidc"`

              default: oidc

            - `issuer: optional string or null`

              The federation issuer's URL. Null when the presented credential failed verification.

        - `ip_address: optional string or null`

        - `subject: optional string or null`

          The provider's verified identifier for the caller; its form depends on the provider.

        - `user_agent: optional string or null`

      - `AttestedDeviceActor object`

        An attested mobile device authenticated via Apple App Attest.

        - `type: optional "attested_device_actor"`

          default: attested_device_actor

        - `external_client_id: string`

        - `kid_hash: string`

        - `ip_address: optional string or null`

        - `user_agent: optional string or null`

    - `field: "billing_address" or "currency" or "invoice_emails" or 5 more`

      The billing detail that was changed.

      - `"billing_address"`

      - `"currency"`

      - `"invoice_emails"`

      - `"legal_name"`

      - `"payment_terms"`

      - `"purchase_order"`

      - `"tax_ids"`

      - `"unspecified"`

    - `id: optional string`

      Unique identifier for the activity e.g. 'activity_abcd1234'

    - `created_at: optional string`

      When this activity occurred.

      format: date-time

    - `organization_id: optional string or null`

      Organization ID this activity is associated with

    - `organization_uuid: optional string or null`

      Organization UUID where the activity occurred. Null when the activity is not tied to an organization (for example, login and logout events or calls to the Compliance API).

  - `BillingEmailsUpdated object`

    The organization's billing email recipients were updated.

    - `type: optional "billing_emails_updated"`

      default: billing_emails_updated

    - `actor: APIActor or UserActor or UnauthenticatedUserActor or 9 more`

      - `APIActor object`

        - `type: optional "api_actor"`

          default: api_actor

        - `api_key_id: string`

        - `ip_address: string`

        - `user_agent: string`

      - `UserActor object`

        - `type: optional "user_actor"`

          default: user_actor

        - `email_address: string`

          format: email

        - `ip_address: string`

        - `user_agent: string`

        - `user_id: string`

      - `UnauthenticatedUserActor object`

        - `type: optional "unauthenticated_user_actor"`

          default: unauthenticated_user_actor

        - `ip_address: string`

        - `user_agent: string`

        - `unauthenticated_email_address: optional string or null`

          format: email

      - `AnthropicActor object`

        - `type: optional "anthropic_actor"`

          default: anthropic_actor

        - `email_address: optional string or null`

          format: email

      - `SystemActor object`

        Automated background processing performed by Anthropic systems, acting
        without a user or customer credential.

        - `type: optional "system_actor"`

          default: system_actor

        - `service: optional string or null`

          Name of the automated process that performed the action, when known.

      - `AgentActor object`

        An agent acting under its own identity rather than a user's.

        - `type: optional "agent_actor"`

          default: agent_actor

        - `agent_id: string`

          The agent's ID, such as "cagt_01HX...".

      - `AdminAPIKeyActor object`

        - `type: optional "admin_api_key_actor"`

          default: admin_api_key_actor

        - `admin_api_key_id: string`

        - `ip_address: string`

        - `user_agent: string`

      - `ServiceAccountActor object`

        - `type: optional "service_account_actor"`

          default: service_account_actor

        - `ip_address: string`

        - `service_account_id: string`

        - `user_agent: string`

      - `ScimDirectorySyncActor object`

        - `type: optional "scim_directory_sync_actor"`

          default: scim_directory_sync_actor

        - `directory_id: string`

        - `workos_event_id: string`

        - `idp_connection_type: optional string or null`

      - `FederatedIdentityActor object`

        A federated external workload authenticated via a verified OIDC token.

        Carries the verified issuer, subject, and audience claims from the
        presented JWT.

        - `type: optional "federated_identity_actor"`

          default: federated_identity_actor

        - `issuer: string`

        - `subject: string`

        - `audience: optional array of string`

        - `ip_address: optional string or null`

        - `user_agent: optional string or null`

      - `FederatedActor object`

        An external identity asserted by a trusted provider — a cloud-provider
        gateway or a customer-registered federation issuer — acting without an
        Anthropic-provisioned account or service account.

        - `type: optional "federated_actor"`

          default: federated_actor

        - `provider: Aws or Azure or Gcp or Oidc`

          - `Aws object`

            Asserting party: the AWS account the organization is bound to.

            - `type: optional "aws"`

              default: aws

            - `account_id: string`

            - `signed_principal: string`

              The AWS-signed ARN of the IAM principal that requested the token.

          - `Azure object`

            Asserting party: the Azure subscription the organization is bound to.

            - `type: optional "azure"`

              default: azure

            - `subscription_id: string`

          - `Gcp object`

            Asserting party: the GCP project the organization is bound to.

            - `type: optional "gcp"`

              default: gcp

            - `project_number: string`

          - `Oidc object`

            Asserting party: a customer-registered OIDC federation issuer.

            - `type: optional "oidc"`

              default: oidc

            - `issuer: optional string or null`

              The federation issuer's URL. Null when the presented credential failed verification.

        - `ip_address: optional string or null`

        - `subject: optional string or null`

          The provider's verified identifier for the caller; its form depends on the provider.

        - `user_agent: optional string or null`

      - `AttestedDeviceActor object`

        An attested mobile device authenticated via Apple App Attest.

        - `type: optional "attested_device_actor"`

          default: attested_device_actor

        - `external_client_id: string`

        - `kid_hash: string`

        - `ip_address: optional string or null`

        - `user_agent: optional string or null`

    - `id: optional string`

      Unique identifier for the activity e.g. 'activity_abcd1234'

    - `cc_email_count: optional number or null`

      Number of 'cc' email recipients.

    - `created_at: optional string`

      When this activity occurred.

      format: date-time

    - `organization_id: optional string or null`

      Organization ID this activity is associated with

    - `organization_uuid: optional string or null`

      Organization UUID where the activity occurred. Null when the activity is not tied to an organization (for example, login and logout events or calls to the Compliance API).

    - `primary_email_set: optional boolean or null`

      Whether a primary billing email is configured.

    - `to_email_count: optional number or null`

      Number of 'to' email recipients.

  - `CcrAgentCreated object`

    A Claude Code agent was created.

    - `type: optional "ccr_agent_created"`

      default: ccr_agent_created

    - `actor: APIActor or UserActor or UnauthenticatedUserActor or 9 more`

      - `APIActor object`

        - `type: optional "api_actor"`

          default: api_actor

        - `api_key_id: string`

        - `ip_address: string`

        - `user_agent: string`

      - `UserActor object`

        - `type: optional "user_actor"`

          default: user_actor

        - `email_address: string`

          format: email

        - `ip_address: string`

        - `user_agent: string`

        - `user_id: string`

      - `UnauthenticatedUserActor object`

        - `type: optional "unauthenticated_user_actor"`

          default: unauthenticated_user_actor

        - `ip_address: string`

        - `user_agent: string`

        - `unauthenticated_email_address: optional string or null`

          format: email

      - `AnthropicActor object`

        - `type: optional "anthropic_actor"`

          default: anthropic_actor

        - `email_address: optional string or null`

          format: email

      - `SystemActor object`

        Automated background processing performed by Anthropic systems, acting
        without a user or customer credential.

        - `type: optional "system_actor"`

          default: system_actor

        - `service: optional string or null`

          Name of the automated process that performed the action, when known.

      - `AgentActor object`

        An agent acting under its own identity rather than a user's.

        - `type: optional "agent_actor"`

          default: agent_actor

        - `agent_id: string`

          The agent's ID, such as "cagt_01HX...".

      - `AdminAPIKeyActor object`

        - `type: optional "admin_api_key_actor"`

          default: admin_api_key_actor

        - `admin_api_key_id: string`

        - `ip_address: string`

        - `user_agent: string`

      - `ServiceAccountActor object`

        - `type: optional "service_account_actor"`

          default: service_account_actor

        - `ip_address: string`

        - `service_account_id: string`

        - `user_agent: string`

      - `ScimDirectorySyncActor object`

        - `type: optional "scim_directory_sync_actor"`

          default: scim_directory_sync_actor

        - `directory_id: string`

        - `workos_event_id: string`

        - `idp_connection_type: optional string or null`

      - `FederatedIdentityActor object`

        A federated external workload authenticated via a verified OIDC token.

        Carries the verified issuer, subject, and audience claims from the
        presented JWT.

        - `type: optional "federated_identity_actor"`

          default: federated_identity_actor

        - `issuer: string`

        - `subject: string`

        - `audience: optional array of string`

        - `ip_address: optional string or null`

        - `user_agent: optional string or null`

      - `FederatedActor object`

        An external identity asserted by a trusted provider — a cloud-provider
        gateway or a customer-registered federation issuer — acting without an
        Anthropic-provisioned account or service account.

        - `type: optional "federated_actor"`

          default: federated_actor

        - `provider: Aws or Azure or Gcp or Oidc`

          - `Aws object`

            Asserting party: the AWS account the organization is bound to.

            - `type: optional "aws"`

              default: aws

            - `account_id: string`

            - `signed_principal: string`

              The AWS-signed ARN of the IAM principal that requested the token.

          - `Azure object`

            Asserting party: the Azure subscription the organization is bound to.

            - `type: optional "azure"`

              default: azure

            - `subscription_id: string`

          - `Gcp object`

            Asserting party: the GCP project the organization is bound to.

            - `type: optional "gcp"`

              default: gcp

            - `project_number: string`

          - `Oidc object`

            Asserting party: a customer-registered OIDC federation issuer.

            - `type: optional "oidc"`

              default: oidc

            - `issuer: optional string or null`

              The federation issuer's URL. Null when the presented credential failed verification.

        - `ip_address: optional string or null`

        - `subject: optional string or null`

          The provider's verified identifier for the caller; its form depends on the provider.

        - `user_agent: optional string or null`

      - `AttestedDeviceActor object`

        An attested mobile device authenticated via Apple App Attest.

        - `type: optional "attested_device_actor"`

          default: attested_device_actor

        - `external_client_id: string`

        - `kid_hash: string`

        - `ip_address: optional string or null`

        - `user_agent: optional string or null`

    - `agent_id: string`

      The agent that was created, e.g. "cagt_01HX...".

    - `default_source_urls_truncated: boolean`

      Whether default_source_urls was capped and omits some of the granted repositories.

    - `display_name: string`

      The agent's display name at creation time.

    - `omitted_source_url_count: number`

      Number of default repository entries that could not be safely rendered as a credential-free URL and were omitted from default_source_urls. A non-zero value with an empty list means repositories were granted but could not be displayed — not that all repositories were removed.

    - `slug: string`

      The agent's URL-safe identifier, unique within the organization.

    - `id: optional string`

      Unique identifier for the activity e.g. 'activity_abcd1234'

    - `created_at: optional string`

      When this activity occurred.

      format: date-time

    - `default_source_urls: optional array of string`

      The repository URLs the agent works on by default, reduced to scheme, host, and path — credentials and query parameters are never included. Empty with a zero omitted_source_url_count means the agent was created without any default repositories; empty with a non-zero count means repositories were granted but could not be safely rendered. At most 100 entries are included; default_source_urls_truncated indicates when more were granted.

    - `delegation_result_policy: optional string or null`

      Whether members review results before Claude posts them, for Claude Tag tasks that use a member's personal connectors: "choice" (each member chooses), "review" (members review every result), or "direct" (reviewing every result is not offered). Owners set it for the whole organization, on the organization-level agent. A value stored earlier on a workspace's or channel's agent can still apply there. Takes effect only on the Enterprise plan. Omitted when the agent has no value of its own.

    - `guest_policy: optional string or null`

      Whether the agent responds in Slack channels that include guest users, and in Slack Connect channels shared with other organizations: "allow", "restrict", or "channel" (the agent responds, using only that channel's own content and configuration). In Slack Connect channels "allow" gives at most "channel" access. Omitted when the agent inherits the default policy.

    - `organization_id: optional string or null`

      Organization ID this activity is associated with

    - `organization_uuid: optional string or null`

      Organization UUID where the activity occurred. Null when the activity is not tied to an organization (for example, login and logout events or calls to the Compliance API).

    - `slack_alias: optional string or null`

      The Slack trigger word that routes mentions to this agent. An empty value means the agent responds to bare "@Claude" mentions. Omitted when the agent is not addressable from Slack.

  - `CcrAgentDeleted object`

    A Claude Code agent was deleted.

    - `type: optional "ccr_agent_deleted"`

      default: ccr_agent_deleted

    - `actor: APIActor or UserActor or UnauthenticatedUserActor or 9 more`

      - `APIActor object`

        - `type: optional "api_actor"`

          default: api_actor

        - `api_key_id: string`

        - `ip_address: string`

        - `user_agent: string`

      - `UserActor object`

        - `type: optional "user_actor"`

          default: user_actor

        - `email_address: string`

          format: email

        - `ip_address: string`

        - `user_agent: string`

        - `user_id: string`

      - `UnauthenticatedUserActor object`

        - `type: optional "unauthenticated_user_actor"`

          default: unauthenticated_user_actor

        - `ip_address: string`

        - `user_agent: string`

        - `unauthenticated_email_address: optional string or null`

          format: email

      - `AnthropicActor object`

        - `type: optional "anthropic_actor"`

          default: anthropic_actor

        - `email_address: optional string or null`

          format: email

      - `SystemActor object`

        Automated background processing performed by Anthropic systems, acting
        without a user or customer credential.

        - `type: optional "system_actor"`

          default: system_actor

        - `service: optional string or null`

          Name of the automated process that performed the action, when known.

      - `AgentActor object`

        An agent acting under its own identity rather than a user's.

        - `type: optional "agent_actor"`

          default: agent_actor

        - `agent_id: string`

          The agent's ID, such as "cagt_01HX...".

      - `AdminAPIKeyActor object`

        - `type: optional "admin_api_key_actor"`

          default: admin_api_key_actor

        - `admin_api_key_id: string`

        - `ip_address: string`

        - `user_agent: string`

      - `ServiceAccountActor object`

        - `type: optional "service_account_actor"`

          default: service_account_actor

        - `ip_address: string`

        - `service_account_id: string`

        - `user_agent: string`

      - `ScimDirectorySyncActor object`

        - `type: optional "scim_directory_sync_actor"`

          default: scim_directory_sync_actor

        - `directory_id: string`

        - `workos_event_id: string`

        - `idp_connection_type: optional string or null`

      - `FederatedIdentityActor object`

        A federated external workload authenticated via a verified OIDC token.

        Carries the verified issuer, subject, and audience claims from the
        presented JWT.

        - `type: optional "federated_identity_actor"`

          default: federated_identity_actor

        - `issuer: string`

        - `subject: string`

        - `audience: optional array of string`

        - `ip_address: optional string or null`

        - `user_agent: optional string or null`

      - `FederatedActor object`

        An external identity asserted by a trusted provider — a cloud-provider
        gateway or a customer-registered federation issuer — acting without an
        Anthropic-provisioned account or service account.

        - `type: optional "federated_actor"`

          default: federated_actor

        - `provider: Aws or Azure or Gcp or Oidc`

          - `Aws object`

            Asserting party: the AWS account the organization is bound to.

            - `type: optional "aws"`

              default: aws

            - `account_id: string`

            - `signed_principal: string`

              The AWS-signed ARN of the IAM principal that requested the token.

          - `Azure object`

            Asserting party: the Azure subscription the organization is bound to.

            - `type: optional "azure"`

              default: azure

            - `subscription_id: string`

          - `Gcp object`

            Asserting party: the GCP project the organization is bound to.

            - `type: optional "gcp"`

              default: gcp

            - `project_number: string`

          - `Oidc object`

            Asserting party: a customer-registered OIDC federation issuer.

            - `type: optional "oidc"`

              default: oidc

            - `issuer: optional string or null`

              The federation issuer's URL. Null when the presented credential failed verification.

        - `ip_address: optional string or null`

        - `subject: optional string or null`

          The provider's verified identifier for the caller; its form depends on the provider.

        - `user_agent: optional string or null`

      - `AttestedDeviceActor object`

        An attested mobile device authenticated via Apple App Attest.

        - `type: optional "attested_device_actor"`

          default: attested_device_actor

        - `external_client_id: string`

        - `kid_hash: string`

        - `ip_address: optional string or null`

        - `user_agent: optional string or null`

    - `agent_id: string`

      The agent that was deleted, e.g. "cagt_01HX...".

    - `cascaded_agent_ids_truncated: boolean`

      True when the request that deleted agent_id deleted more agents with it than cascaded_agent_ids lists, which is capped at 100. Always false on an event whose cascaded_from_agent_id is set.

    - `id: optional string`

      Unique identifier for the activity e.g. 'activity_abcd1234'

    - `cascaded_agent_ids: optional array of string`

      Agents assigned to individual Slack channels that the same request also deleted because agent_id was the agent assigned to their entire Slack workspace. Each of them normally also has an event of its own, whose cascaded_from_agent_id is this agent_id. That event can be dated later than this one. Earlier deletions may have no such events, and others may lack some. To count deleted agents without counting one twice, count distinct agent IDs across agent_id and this list. Empty when no such agents were deleted, and always empty on an event whose cascaded_from_agent_id is set. Capped at 100 entries; cascaded_agent_ids_truncated is set when more were deleted.

    - `cascaded_from_agent_id: optional string or null`

      When set, the Slack workspace's dedicated agent whose deletion attempt caused this agent to be deleted. The parent's own deletion may have failed after the cascade committed — check for a separate event with agent_id = cascaded_from_agent_id to confirm. Unset on a direct deletion.

    - `created_at: optional string`

      When this activity occurred.

      format: date-time

    - `organization_id: optional string or null`

      Organization ID this activity is associated with

    - `organization_uuid: optional string or null`

      Organization UUID where the activity occurred. Null when the activity is not tied to an organization (for example, login and logout events or calls to the Compliance API).

  - `CcrAgentProxyAnthropicOidcTokenExchanged object`

    The Claude Code agent proxy exchanged a minted identity token for short-lived credentials in the organization's own cloud. Recorded for exchange targets only (such as "aws" and "gcp"; the "direct" target has no exchange step). One event is recorded per exchange call; a request served from the proxy's exchanged-credential cache does not exchange again and is not recorded here. Per-request detail for traffic the credentials were injected into is available in the agent proxy network events.

    - `type: optional "ccr_agent_proxy_anthropic_oidc_token_exchanged"`

      default: ccr_agent_proxy_anthropic_oidc_token_exchanged

    - `actor: APIActor or UserActor or UnauthenticatedUserActor or 9 more`

      - `APIActor object`

        - `type: optional "api_actor"`

          default: api_actor

        - `api_key_id: string`

        - `ip_address: string`

        - `user_agent: string`

      - `UserActor object`

        - `type: optional "user_actor"`

          default: user_actor

        - `email_address: string`

          format: email

        - `ip_address: string`

        - `user_agent: string`

        - `user_id: string`

      - `UnauthenticatedUserActor object`

        - `type: optional "unauthenticated_user_actor"`

          default: unauthenticated_user_actor

        - `ip_address: string`

        - `user_agent: string`

        - `unauthenticated_email_address: optional string or null`

          format: email

      - `AnthropicActor object`

        - `type: optional "anthropic_actor"`

          default: anthropic_actor

        - `email_address: optional string or null`

          format: email

      - `SystemActor object`

        Automated background processing performed by Anthropic systems, acting
        without a user or customer credential.

        - `type: optional "system_actor"`

          default: system_actor

        - `service: optional string or null`

          Name of the automated process that performed the action, when known.

      - `AgentActor object`

        An agent acting under its own identity rather than a user's.

        - `type: optional "agent_actor"`

          default: agent_actor

        - `agent_id: string`

          The agent's ID, such as "cagt_01HX...".

      - `AdminAPIKeyActor object`

        - `type: optional "admin_api_key_actor"`

          default: admin_api_key_actor

        - `admin_api_key_id: string`

        - `ip_address: string`

        - `user_agent: string`

      - `ServiceAccountActor object`

        - `type: optional "service_account_actor"`

          default: service_account_actor

        - `ip_address: string`

        - `service_account_id: string`

        - `user_agent: string`

      - `ScimDirectorySyncActor object`

        - `type: optional "scim_directory_sync_actor"`

          default: scim_directory_sync_actor

        - `directory_id: string`

        - `workos_event_id: string`

        - `idp_connection_type: optional string or null`

      - `FederatedIdentityActor object`

        A federated external workload authenticated via a verified OIDC token.

        Carries the verified issuer, subject, and audience claims from the
        presented JWT.

        - `type: optional "federated_identity_actor"`

          default: federated_identity_actor

        - `issuer: string`

        - `subject: string`

        - `audience: optional array of string`

        - `ip_address: optional string or null`

        - `user_agent: optional string or null`

      - `FederatedActor object`

        An external identity asserted by a trusted provider — a cloud-provider
        gateway or a customer-registered federation issuer — acting without an
        Anthropic-provisioned account or service account.

        - `type: optional "federated_actor"`

          default: federated_actor

        - `provider: Aws or Azure or Gcp or Oidc`

          - `Aws object`

            Asserting party: the AWS account the organization is bound to.

            - `type: optional "aws"`

              default: aws

            - `account_id: string`

            - `signed_principal: string`

              The AWS-signed ARN of the IAM principal that requested the token.

          - `Azure object`

            Asserting party: the Azure subscription the organization is bound to.

            - `type: optional "azure"`

              default: azure

            - `subscription_id: string`

          - `Gcp object`

            Asserting party: the GCP project the organization is bound to.

            - `type: optional "gcp"`

              default: gcp

            - `project_number: string`

          - `Oidc object`

            Asserting party: a customer-registered OIDC federation issuer.

            - `type: optional "oidc"`

              default: oidc

            - `issuer: optional string or null`

              The federation issuer's URL. Null when the presented credential failed verification.

        - `ip_address: optional string or null`

        - `subject: optional string or null`

          The provider's verified identifier for the caller; its form depends on the provider.

        - `user_agent: optional string or null`

      - `AttestedDeviceActor object`

        An attested mobile device authenticated via Apple App Attest.

        - `type: optional "attested_device_actor"`

          default: attested_device_actor

        - `external_client_id: string`

        - `kid_hash: string`

        - `ip_address: optional string or null`

        - `user_agent: optional string or null`

    - `agent_id: string`

      The Claude Code agent that owns the session, e.g. "cagt_01HX...". Empty when the session is not owned by an agent.

    - `credential_id: string`

      The credential row the exchange ran for, e.g. "apc_01HX...".

    - `profile_id: string`

      The agent proxy profile the credential belongs to, e.g. "capp_01HX...".

    - `role_arn: string`

      The IAM role the token was exchanged for ("aws" target), e.g. "arn:aws:iam::123456789012:role/example-role". Empty for other targets.

    - `role_session_name: string`

      The role session name the temporary credentials were issued under ("aws" target), matching the session name recorded in the organization's own AWS CloudTrail log. Empty for other targets.

    - `service_account: string`

      The Google Cloud service account the federated token was exchanged into ("gcp" target), e.g. "example@example-project.iam.gserviceaccount.com". Empty when the federated token was used directly, and for other targets.

    - `session_id: string`

      The Claude Code session whose request triggered the exchange, e.g. "cse_01HX..." or "session_01HX..." (the session's ID is carried in whichever tagged form the session's credential presented).

    - `target: string`

      The credential's configured target, e.g. "aws" or "gcp".

    - `id: optional string`

      Unique identifier for the activity e.g. 'activity_abcd1234'

    - `created_at: optional string`

      When this activity occurred.

      format: date-time

    - `credentials_expire_at: optional string or null`

      When the exchanged cloud credentials expire. Unset when the cloud provider did not return a lifetime; such credentials were used for the single triggering request and not cached.

      format: date-time

    - `organization_id: optional string or null`

      Organization ID this activity is associated with

    - `organization_uuid: optional string or null`

      Organization UUID where the activity occurred. Null when the activity is not tied to an organization (for example, login and logout events or calls to the Compliance API).

    - `slack_threads: optional array of object`

      The Slack threads in the session's provenance, when the session originated from Slack. At most 64 entries are included.

      - `channel_id: string`

        The Slack channel ID, e.g. "C0123ABCDE".

      - `enterprise_id: string`

        The Slack Enterprise Grid organization ID, e.g. "E0123ABCDE". Empty for workspaces that are not part of an Enterprise Grid.

      - `team_id: string`

        The Slack workspace (team) ID, e.g. "T0123ABCDE".

      - `thread_ts: string`

        The Slack thread timestamp within the channel, e.g. "1714000000.123456". Empty when no thread is recorded, for example for a session bound to a whole channel, or one that began before its thread existed.

  - `CcrAgentProxyAnthropicOidcTokenMinted object`

    The Claude Code agent proxy minted a short-lived identity token for an anthropic_oidc credential. One event is recorded per fresh token issuance; a request served from the proxy's short-lived token cache does not mint a new token and is not recorded here. Per-request detail for traffic the credential was injected into is available in the agent proxy network events.

    - `type: optional "ccr_agent_proxy_anthropic_oidc_token_minted"`

      default: ccr_agent_proxy_anthropic_oidc_token_minted

    - `actor: APIActor or UserActor or UnauthenticatedUserActor or 9 more`

      - `APIActor object`

        - `type: optional "api_actor"`

          default: api_actor

        - `api_key_id: string`

        - `ip_address: string`

        - `user_agent: string`

      - `UserActor object`

        - `type: optional "user_actor"`

          default: user_actor

        - `email_address: string`

          format: email

        - `ip_address: string`

        - `user_agent: string`

        - `user_id: string`

      - `UnauthenticatedUserActor object`

        - `type: optional "unauthenticated_user_actor"`

          default: unauthenticated_user_actor

        - `ip_address: string`

        - `user_agent: string`

        - `unauthenticated_email_address: optional string or null`

          format: email

      - `AnthropicActor object`

        - `type: optional "anthropic_actor"`

          default: anthropic_actor

        - `email_address: optional string or null`

          format: email

      - `SystemActor object`

        Automated background processing performed by Anthropic systems, acting
        without a user or customer credential.

        - `type: optional "system_actor"`

          default: system_actor

        - `service: optional string or null`

          Name of the automated process that performed the action, when known.

      - `AgentActor object`

        An agent acting under its own identity rather than a user's.

        - `type: optional "agent_actor"`

          default: agent_actor

        - `agent_id: string`

          The agent's ID, such as "cagt_01HX...".

      - `AdminAPIKeyActor object`

        - `type: optional "admin_api_key_actor"`

          default: admin_api_key_actor

        - `admin_api_key_id: string`

        - `ip_address: string`

        - `user_agent: string`

      - `ServiceAccountActor object`

        - `type: optional "service_account_actor"`

          default: service_account_actor

        - `ip_address: string`

        - `service_account_id: string`

        - `user_agent: string`

      - `ScimDirectorySyncActor object`

        - `type: optional "scim_directory_sync_actor"`

          default: scim_directory_sync_actor

        - `directory_id: string`

        - `workos_event_id: string`

        - `idp_connection_type: optional string or null`

      - `FederatedIdentityActor object`

        A federated external workload authenticated via a verified OIDC token.

        Carries the verified issuer, subject, and audience claims from the
        presented JWT.

        - `type: optional "federated_identity_actor"`

          default: federated_identity_actor

        - `issuer: string`

        - `subject: string`

        - `audience: optional array of string`

        - `ip_address: optional string or null`

        - `user_agent: optional string or null`

      - `FederatedActor object`

        An external identity asserted by a trusted provider — a cloud-provider
        gateway or a customer-registered federation issuer — acting without an
        Anthropic-provisioned account or service account.

        - `type: optional "federated_actor"`

          default: federated_actor

        - `provider: Aws or Azure or Gcp or Oidc`

          - `Aws object`

            Asserting party: the AWS account the organization is bound to.

            - `type: optional "aws"`

              default: aws

            - `account_id: string`

            - `signed_principal: string`

              The AWS-signed ARN of the IAM principal that requested the token.

          - `Azure object`

            Asserting party: the Azure subscription the organization is bound to.

            - `type: optional "azure"`

              default: azure

            - `subscription_id: string`

          - `Gcp object`

            Asserting party: the GCP project the organization is bound to.

            - `type: optional "gcp"`

              default: gcp

            - `project_number: string`

          - `Oidc object`

            Asserting party: a customer-registered OIDC federation issuer.

            - `type: optional "oidc"`

              default: oidc

            - `issuer: optional string or null`

              The federation issuer's URL. Null when the presented credential failed verification.

        - `ip_address: optional string or null`

        - `subject: optional string or null`

          The provider's verified identifier for the caller; its form depends on the provider.

        - `user_agent: optional string or null`

      - `AttestedDeviceActor object`

        An attested mobile device authenticated via Apple App Attest.

        - `type: optional "attested_device_actor"`

          default: attested_device_actor

        - `external_client_id: string`

        - `kid_hash: string`

        - `ip_address: optional string or null`

        - `user_agent: optional string or null`

    - `agent_id: string`

      The Claude Code agent that owns the session, e.g. "cagt_01HX...". Empty when the session is not owned by an agent.

    - `audience: string`

      The minted token's audience: the fixed token-exchange audience for the "aws" target, the credential row's Google workload identity pool provider URL for the "gcp" target, or the row's configured audience for the "direct" target.

    - `credential_id: string`

      The credential row the token was minted for, e.g. "apc_01HX...".

    - `issuance_path: "broker_report" or "direct" or "proxy_record" or "unspecified"`

      Which record of the issuance this event is. Unspecified on events published before this field existed.

      - `"broker_report"`

      - `"direct"`

      - `"proxy_record"`

      - `"unspecified"`

    - `mint_jti: string`

      The identifier of the mint attempt, a bare UUID. One mint through the Claude Tag mint broker produces two minted events that carry the same value, the broker's own report and the agent proxy's record. A reader counts issuances from the broker's reports by distinct report_id. Each non-empty value belongs to at most one issued token. Empty on events for mints that did not travel through the broker.

    - `profile_id: string`

      The agent proxy profile the credential belongs to, e.g. "capp_01HX...".

    - `report_id: string`

      The identity of the mint broker's report itself, a bare UUID. The broker mints it once per report and delivery retries repeat it, so several events carrying one report_id are duplicates of one report and collapse to one issuance. Present on broker_report events only.

    - `session_id: string`

      The Claude Code session whose request triggered the mint, e.g. "cse_01HX..." or "session_01HX..." (the session's ID is carried in whichever tagged form the session's credential presented).

    - `target: string`

      The credential's configured target, e.g. "aws", "gcp", or "direct".

    - `test_mint: string`

      Set when the token was minted by the gateway verification test that runs while an admin registers a custom-gateway audience: "wrong_subject" for the probe token the gateway must reject, "right_subject" for the control token it must accept. Empty for tokens minted for live sessions.

    - `id: optional string`

      Unique identifier for the activity e.g. 'activity_abcd1234'

    - `created_at: optional string`

      When this activity occurred.

      format: date-time

    - `grant_source: optional "bundle_attach_rule" or "profile_binding" or "unspecified" or null`

      What allowed the session to use the credential's profile for this mint: "profile_binding" (a binding of the profile covers the session, such as a binding to its organization or agent; reported even when a rule also applies) or "bundle_attach_rule" (a rule attached the profile to the session's Slack channel). Values may be added over time. Set only on the mint broker's reports, whose issuance_path is `broker_report`. Absent on other events and on events published before this field existed.

      - `"bundle_attach_rule"`

      - `"profile_binding"`

      - `"unspecified"`

    - `organization_id: optional string or null`

      Organization ID this activity is associated with

    - `organization_uuid: optional string or null`

      Organization UUID where the activity occurred. Null when the activity is not tied to an organization (for example, login and logout events or calls to the Compliance API).

    - `slack_threads: optional array of object`

      The Slack threads in the session's provenance, when the session originated from Slack. At most 64 entries are included.

      - `channel_id: string`

        The Slack channel ID, e.g. "C0123ABCDE".

      - `enterprise_id: string`

        The Slack Enterprise Grid organization ID, e.g. "E0123ABCDE". Empty for workspaces that are not part of an Enterprise Grid.

      - `team_id: string`

        The Slack workspace (team) ID, e.g. "T0123ABCDE".

      - `thread_ts: string`

        The Slack thread timestamp within the channel, e.g. "1714000000.123456". Empty when no thread is recorded, for example for a session bound to a whole channel, or one that began before its thread existed.

    - `token_expires_at: optional string or null`

      When the minted token expires.

      format: date-time

    - `token_jti: optional string or null`

      The issued token's unique identifier (its `jti` claim), for matching this event to the token a gateway or cloud provider received; not the same value as mint_jti. Set only when issuance_path is `proxy_record` or `direct`, for live sessions, and only when the identifier could be read.

  - `CcrAgentProxyCredentialCreated object`

    A Claude Code agent proxy credential was created. Credentials hold the secrets the agent proxy injects into requests Claude Code sessions send to approved external services; each credential belongs to an agent proxy profile. Audit events carry only credential names and settings, never the secret material itself.

    - `type: optional "ccr_agent_proxy_credential_created"`

      default: ccr_agent_proxy_credential_created

    - `actor: APIActor or UserActor or UnauthenticatedUserActor or 9 more`

      - `APIActor object`

        - `type: optional "api_actor"`

          default: api_actor

        - `api_key_id: string`

        - `ip_address: string`

        - `user_agent: string`

      - `UserActor object`

        - `type: optional "user_actor"`

          default: user_actor

        - `email_address: string`

          format: email

        - `ip_address: string`

        - `user_agent: string`

        - `user_id: string`

      - `UnauthenticatedUserActor object`

        - `type: optional "unauthenticated_user_actor"`

          default: unauthenticated_user_actor

        - `ip_address: string`

        - `user_agent: string`

        - `unauthenticated_email_address: optional string or null`

          format: email

      - `AnthropicActor object`

        - `type: optional "anthropic_actor"`

          default: anthropic_actor

        - `email_address: optional string or null`

          format: email

      - `SystemActor object`

        Automated background processing performed by Anthropic systems, acting
        without a user or customer credential.

        - `type: optional "system_actor"`

          default: system_actor

        - `service: optional string or null`

          Name of the automated process that performed the action, when known.

      - `AgentActor object`

        An agent acting under its own identity rather than a user's.

        - `type: optional "agent_actor"`

          default: agent_actor

        - `agent_id: string`

          The agent's ID, such as "cagt_01HX...".

      - `AdminAPIKeyActor object`

        - `type: optional "admin_api_key_actor"`

          default: admin_api_key_actor

        - `admin_api_key_id: string`

        - `ip_address: string`

        - `user_agent: string`

      - `ServiceAccountActor object`

        - `type: optional "service_account_actor"`

          default: service_account_actor

        - `ip_address: string`

        - `service_account_id: string`

        - `user_agent: string`

      - `ScimDirectorySyncActor object`

        - `type: optional "scim_directory_sync_actor"`

          default: scim_directory_sync_actor

        - `directory_id: string`

        - `workos_event_id: string`

        - `idp_connection_type: optional string or null`

      - `FederatedIdentityActor object`

        A federated external workload authenticated via a verified OIDC token.

        Carries the verified issuer, subject, and audience claims from the
        presented JWT.

        - `type: optional "federated_identity_actor"`

          default: federated_identity_actor

        - `issuer: string`

        - `subject: string`

        - `audience: optional array of string`

        - `ip_address: optional string or null`

        - `user_agent: optional string or null`

      - `FederatedActor object`

        An external identity asserted by a trusted provider — a cloud-provider
        gateway or a customer-registered federation issuer — acting without an
        Anthropic-provisioned account or service account.

        - `type: optional "federated_actor"`

          default: federated_actor

        - `provider: Aws or Azure or Gcp or Oidc`

          - `Aws object`

            Asserting party: the AWS account the organization is bound to.

            - `type: optional "aws"`

              default: aws

            - `account_id: string`

            - `signed_principal: string`

              The AWS-signed ARN of the IAM principal that requested the token.

          - `Azure object`

            Asserting party: the Azure subscription the organization is bound to.

            - `type: optional "azure"`

              default: azure

            - `subscription_id: string`

          - `Gcp object`

            Asserting party: the GCP project the organization is bound to.

            - `type: optional "gcp"`

              default: gcp

            - `project_number: string`

          - `Oidc object`

            Asserting party: a customer-registered OIDC federation issuer.

            - `type: optional "oidc"`

              default: oidc

            - `issuer: optional string or null`

              The federation issuer's URL. Null when the presented credential failed verification.

        - `ip_address: optional string or null`

        - `subject: optional string or null`

          The provider's verified identifier for the caller; its form depends on the provider.

        - `user_agent: optional string or null`

      - `AttestedDeviceActor object`

        An attested mobile device authenticated via Apple App Attest.

        - `type: optional "attested_device_actor"`

          default: attested_device_actor

        - `external_client_id: string`

        - `kid_hash: string`

        - `ip_address: optional string or null`

        - `user_agent: optional string or null`

    - `credential_id: string`

      The credential that was created, e.g. "apc_01HX...".

    - `credential_type: string`

      The kind of credential, e.g. "bearer", "basic", "github_app", "mtls".

    - `display_name: string`

      The credential's display name.

    - `host_constraint_truncated: boolean`

      Whether host_constraint was capped and omits some of the configured host name patterns.

    - `profile_id: string`

      The agent proxy profile the credential belongs to, e.g. "capp_01HX...".

    - `id: optional string`

      Unique identifier for the activity e.g. 'activity_abcd1234'

    - `authorization_basis: optional object or null`

      How the actor was authorized to create this credential. Absent on system-initiated operations and on credentials created via a provisioning link.

      - `slack_channel_id: string`

        The Slack channel the credential's agent proxy profile is bound to, e.g. "C01ABC...".

      - `slack_enterprise_id: string`

        The Slack Enterprise Grid organization containing the workspace, e.g. "E01ABC...". Empty when the workspace does not belong to an Enterprise Grid organization.

      - `slack_team_id: string`

        The Slack workspace the credential's agent proxy profile is bound to, e.g. "T01ABC...".

      - `via_entitlement_leg: boolean`

        True when the actor's permission came from a custom role assigned in Roles & permissions. False when it came from a built-in Owner or Admin role.

      - `via_full_manage: boolean`

        True when the actor held the organization-wide Claude Tag management permission. False when the actor was instead authorized for the Slack channel identified below, either via the per-channel `claude_tag_channel:manage` permission or, when `via_account_assignment` is true, via a direct channel-manager assignment.

      - `granting_role_ids: optional array of string`

        The tagged IDs of the custom roles that granted the actor the per-channel `claude_tag_channel:manage` permission, e.g. "rbac_role_01HX...". Empty when `via_full_manage` is true (the actor was authorized by the organization-wide permission, so no per-channel role grant was evaluated) and when `via_account_assignment` is true (no role stands behind a direct assignment).

      - `via_account_assignment: optional boolean or null`

        True when the actor was authorized because an owner or admin assigned them directly as a manager of the Slack channel identified below (see ccr_channel_manager_added), rather than through a permission held via a role. When true, `via_full_manage` and `via_entitlement_leg` are false and `granting_role_ids` is empty. Absent on events recorded before direct channel-manager assignments existed; treat absence as false.

    - `created_at: optional string`

      When this activity occurred.

      format: date-time

    - `host_constraint: optional array of string`

      The host name patterns the credential may be sent to, e.g. "api.example.com" or "*.example.com". At most 100 entries are included; host_constraint_truncated indicates when the configured set is larger.

    - `organization_id: optional string or null`

      Organization ID this activity is associated with

    - `organization_uuid: optional string or null`

      Organization UUID where the activity occurred. Null when the activity is not tied to an organization (for example, login and logout events or calls to the Compliance API).

  - `CcrAgentProxyCredentialDeleted object`

    A Claude Code agent proxy credential was deleted. Its secret material was removed and can no longer be sent to any host.

    - `type: optional "ccr_agent_proxy_credential_deleted"`

      default: ccr_agent_proxy_credential_deleted

    - `actor: APIActor or UserActor or UnauthenticatedUserActor or 9 more`

      - `APIActor object`

        - `type: optional "api_actor"`

          default: api_actor

        - `api_key_id: string`

        - `ip_address: string`

        - `user_agent: string`

      - `UserActor object`

        - `type: optional "user_actor"`

          default: user_actor

        - `email_address: string`

          format: email

        - `ip_address: string`

        - `user_agent: string`

        - `user_id: string`

      - `UnauthenticatedUserActor object`

        - `type: optional "unauthenticated_user_actor"`

          default: unauthenticated_user_actor

        - `ip_address: string`

        - `user_agent: string`

        - `unauthenticated_email_address: optional string or null`

          format: email

      - `AnthropicActor object`

        - `type: optional "anthropic_actor"`

          default: anthropic_actor

        - `email_address: optional string or null`

          format: email

      - `SystemActor object`

        Automated background processing performed by Anthropic systems, acting
        without a user or customer credential.

        - `type: optional "system_actor"`

          default: system_actor

        - `service: optional string or null`

          Name of the automated process that performed the action, when known.

      - `AgentActor object`

        An agent acting under its own identity rather than a user's.

        - `type: optional "agent_actor"`

          default: agent_actor

        - `agent_id: string`

          The agent's ID, such as "cagt_01HX...".

      - `AdminAPIKeyActor object`

        - `type: optional "admin_api_key_actor"`

          default: admin_api_key_actor

        - `admin_api_key_id: string`

        - `ip_address: string`

        - `user_agent: string`

      - `ServiceAccountActor object`

        - `type: optional "service_account_actor"`

          default: service_account_actor

        - `ip_address: string`

        - `service_account_id: string`

        - `user_agent: string`

      - `ScimDirectorySyncActor object`

        - `type: optional "scim_directory_sync_actor"`

          default: scim_directory_sync_actor

        - `directory_id: string`

        - `workos_event_id: string`

        - `idp_connection_type: optional string or null`

      - `FederatedIdentityActor object`

        A federated external workload authenticated via a verified OIDC token.

        Carries the verified issuer, subject, and audience claims from the
        presented JWT.

        - `type: optional "federated_identity_actor"`

          default: federated_identity_actor

        - `issuer: string`

        - `subject: string`

        - `audience: optional array of string`

        - `ip_address: optional string or null`

        - `user_agent: optional string or null`

      - `FederatedActor object`

        An external identity asserted by a trusted provider — a cloud-provider
        gateway or a customer-registered federation issuer — acting without an
        Anthropic-provisioned account or service account.

        - `type: optional "federated_actor"`

          default: federated_actor

        - `provider: Aws or Azure or Gcp or Oidc`

          - `Aws object`

            Asserting party: the AWS account the organization is bound to.

            - `type: optional "aws"`

              default: aws

            - `account_id: string`

            - `signed_principal: string`

              The AWS-signed ARN of the IAM principal that requested the token.

          - `Azure object`

            Asserting party: the Azure subscription the organization is bound to.

            - `type: optional "azure"`

              default: azure

            - `subscription_id: string`

          - `Gcp object`

            Asserting party: the GCP project the organization is bound to.

            - `type: optional "gcp"`

              default: gcp

            - `project_number: string`

          - `Oidc object`

            Asserting party: a customer-registered OIDC federation issuer.

            - `type: optional "oidc"`

              default: oidc

            - `issuer: optional string or null`

              The federation issuer's URL. Null when the presented credential failed verification.

        - `ip_address: optional string or null`

        - `subject: optional string or null`

          The provider's verified identifier for the caller; its form depends on the provider.

        - `user_agent: optional string or null`

      - `AttestedDeviceActor object`

        An attested mobile device authenticated via Apple App Attest.

        - `type: optional "attested_device_actor"`

          default: attested_device_actor

        - `external_client_id: string`

        - `kid_hash: string`

        - `ip_address: optional string or null`

        - `user_agent: optional string or null`

    - `credential_id: string`

      The credential that was deleted, e.g. "apc_01HX...".

    - `profile_id: string`

      The agent proxy profile the credential belonged to, e.g. "capp_01HX...". Carried so the deletion can be correlated with the profile's other audit events after the credential row no longer exists.

    - `id: optional string`

      Unique identifier for the activity e.g. 'activity_abcd1234'

    - `authorization_basis: optional object or null`

      How the actor was authorized to delete this credential.

      - `slack_channel_id: string`

        The Slack channel the credential's agent proxy profile is bound to, e.g. "C01ABC...".

      - `slack_enterprise_id: string`

        The Slack Enterprise Grid organization containing the workspace, e.g. "E01ABC...". Empty when the workspace does not belong to an Enterprise Grid organization.

      - `slack_team_id: string`

        The Slack workspace the credential's agent proxy profile is bound to, e.g. "T01ABC...".

      - `via_entitlement_leg: boolean`

        True when the actor's permission came from a custom role assigned in Roles & permissions. False when it came from a built-in Owner or Admin role.

      - `via_full_manage: boolean`

        True when the actor held the organization-wide Claude Tag management permission. False when the actor was instead authorized for the Slack channel identified below, either via the per-channel `claude_tag_channel:manage` permission or, when `via_account_assignment` is true, via a direct channel-manager assignment.

      - `granting_role_ids: optional array of string`

        The tagged IDs of the custom roles that granted the actor the per-channel `claude_tag_channel:manage` permission, e.g. "rbac_role_01HX...". Empty when `via_full_manage` is true (the actor was authorized by the organization-wide permission, so no per-channel role grant was evaluated) and when `via_account_assignment` is true (no role stands behind a direct assignment).

      - `via_account_assignment: optional boolean or null`

        True when the actor was authorized because an owner or admin assigned them directly as a manager of the Slack channel identified below (see ccr_channel_manager_added), rather than through a permission held via a role. When true, `via_full_manage` and `via_entitlement_leg` are false and `granting_role_ids` is empty. Absent on events recorded before direct channel-manager assignments existed; treat absence as false.

    - `created_at: optional string`

      When this activity occurred.

      format: date-time

    - `organization_id: optional string or null`

      Organization ID this activity is associated with

    - `organization_uuid: optional string or null`

      Organization UUID where the activity occurred. Null when the activity is not tied to an organization (for example, login and logout events or calls to the Compliance API).

  - `CcrAgentProxyCredentialRotated object`

    A Claude Code agent proxy credential's secret material was replaced. The replacement keeps the same name, profile, and allowed hosts under a new credential identifier, and everything that referenced the old credential now uses the replacement.

    - `type: optional "ccr_agent_proxy_credential_rotated"`

      default: ccr_agent_proxy_credential_rotated

    - `actor: APIActor or UserActor or UnauthenticatedUserActor or 9 more`

      - `APIActor object`

        - `type: optional "api_actor"`

          default: api_actor

        - `api_key_id: string`

        - `ip_address: string`

        - `user_agent: string`

      - `UserActor object`

        - `type: optional "user_actor"`

          default: user_actor

        - `email_address: string`

          format: email

        - `ip_address: string`

        - `user_agent: string`

        - `user_id: string`

      - `UnauthenticatedUserActor object`

        - `type: optional "unauthenticated_user_actor"`

          default: unauthenticated_user_actor

        - `ip_address: string`

        - `user_agent: string`

        - `unauthenticated_email_address: optional string or null`

          format: email

      - `AnthropicActor object`

        - `type: optional "anthropic_actor"`

          default: anthropic_actor

        - `email_address: optional string or null`

          format: email

      - `SystemActor object`

        Automated background processing performed by Anthropic systems, acting
        without a user or customer credential.

        - `type: optional "system_actor"`

          default: system_actor

        - `service: optional string or null`

          Name of the automated process that performed the action, when known.

      - `AgentActor object`

        An agent acting under its own identity rather than a user's.

        - `type: optional "agent_actor"`

          default: agent_actor

        - `agent_id: string`

          The agent's ID, such as "cagt_01HX...".

      - `AdminAPIKeyActor object`

        - `type: optional "admin_api_key_actor"`

          default: admin_api_key_actor

        - `admin_api_key_id: string`

        - `ip_address: string`

        - `user_agent: string`

      - `ServiceAccountActor object`

        - `type: optional "service_account_actor"`

          default: service_account_actor

        - `ip_address: string`

        - `service_account_id: string`

        - `user_agent: string`

      - `ScimDirectorySyncActor object`

        - `type: optional "scim_directory_sync_actor"`

          default: scim_directory_sync_actor

        - `directory_id: string`

        - `workos_event_id: string`

        - `idp_connection_type: optional string or null`

      - `FederatedIdentityActor object`

        A federated external workload authenticated via a verified OIDC token.

        Carries the verified issuer, subject, and audience claims from the
        presented JWT.

        - `type: optional "federated_identity_actor"`

          default: federated_identity_actor

        - `issuer: string`

        - `subject: string`

        - `audience: optional array of string`

        - `ip_address: optional string or null`

        - `user_agent: optional string or null`

      - `FederatedActor object`

        An external identity asserted by a trusted provider — a cloud-provider
        gateway or a customer-registered federation issuer — acting without an
        Anthropic-provisioned account or service account.

        - `type: optional "federated_actor"`

          default: federated_actor

        - `provider: Aws or Azure or Gcp or Oidc`

          - `Aws object`

            Asserting party: the AWS account the organization is bound to.

            - `type: optional "aws"`

              default: aws

            - `account_id: string`

            - `signed_principal: string`

              The AWS-signed ARN of the IAM principal that requested the token.

          - `Azure object`

            Asserting party: the Azure subscription the organization is bound to.

            - `type: optional "azure"`

              default: azure

            - `subscription_id: string`

          - `Gcp object`

            Asserting party: the GCP project the organization is bound to.

            - `type: optional "gcp"`

              default: gcp

            - `project_number: string`

          - `Oidc object`

            Asserting party: a customer-registered OIDC federation issuer.

            - `type: optional "oidc"`

              default: oidc

            - `issuer: optional string or null`

              The federation issuer's URL. Null when the presented credential failed verification.

        - `ip_address: optional string or null`

        - `subject: optional string or null`

          The provider's verified identifier for the caller; its form depends on the provider.

        - `user_agent: optional string or null`

      - `AttestedDeviceActor object`

        An attested mobile device authenticated via Apple App Attest.

        - `type: optional "attested_device_actor"`

          default: attested_device_actor

        - `external_client_id: string`

        - `kid_hash: string`

        - `ip_address: optional string or null`

        - `user_agent: optional string or null`

    - `credential_id: string`

      The replacement credential, e.g. "apc_01HX...".

    - `credential_type: string`

      The kind of credential, e.g. "bearer", "basic", "github_app", "mtls".

    - `destinations_repointed: number`

      The number of agent proxy destinations that referenced the old credential and now reference the replacement.

    - `display_name: string`

      The credential's display name.

    - `previous_credential_id: string`

      The credential that was replaced, e.g. "apc_01HX...".

    - `profile_id: string`

      The agent proxy profile the credential belongs to, e.g. "capp_01HX...".

    - `rules_repointed: number`

      The number of agent proxy rules that referenced the old credential and now reference the replacement.

    - `id: optional string`

      Unique identifier for the activity e.g. 'activity_abcd1234'

    - `authorization_basis: optional object or null`

      How the actor was authorized to rotate this credential. Absent on automatic rotations initiated by the system rather than by a user.

      - `slack_channel_id: string`

        The Slack channel the credential's agent proxy profile is bound to, e.g. "C01ABC...".

      - `slack_enterprise_id: string`

        The Slack Enterprise Grid organization containing the workspace, e.g. "E01ABC...". Empty when the workspace does not belong to an Enterprise Grid organization.

      - `slack_team_id: string`

        The Slack workspace the credential's agent proxy profile is bound to, e.g. "T01ABC...".

      - `via_entitlement_leg: boolean`

        True when the actor's permission came from a custom role assigned in Roles & permissions. False when it came from a built-in Owner or Admin role.

      - `via_full_manage: boolean`

        True when the actor held the organization-wide Claude Tag management permission. False when the actor was instead authorized for the Slack channel identified below, either via the per-channel `claude_tag_channel:manage` permission or, when `via_account_assignment` is true, via a direct channel-manager assignment.

      - `granting_role_ids: optional array of string`

        The tagged IDs of the custom roles that granted the actor the per-channel `claude_tag_channel:manage` permission, e.g. "rbac_role_01HX...". Empty when `via_full_manage` is true (the actor was authorized by the organization-wide permission, so no per-channel role grant was evaluated) and when `via_account_assignment` is true (no role stands behind a direct assignment).

      - `via_account_assignment: optional boolean or null`

        True when the actor was authorized because an owner or admin assigned them directly as a manager of the Slack channel identified below (see ccr_channel_manager_added), rather than through a permission held via a role. When true, `via_full_manage` and `via_entitlement_leg` are false and `granting_role_ids` is empty. Absent on events recorded before direct channel-manager assignments existed; treat absence as false.

    - `created_at: optional string`

      When this activity occurred.

      format: date-time

    - `organization_id: optional string or null`

      Organization ID this activity is associated with

    - `organization_uuid: optional string or null`

      Organization UUID where the activity occurred. Null when the activity is not tied to an organization (for example, login and logout events or calls to the Compliance API).

  - `CcrAgentProxyCredentialUpdated object`

    A Claude Code agent proxy credential's settings were updated. Only the display name and the allowed host patterns can be updated; the secret material can only be replaced through a rotation.

    - `type: optional "ccr_agent_proxy_credential_updated"`

      default: ccr_agent_proxy_credential_updated

    - `actor: APIActor or UserActor or UnauthenticatedUserActor or 9 more`

      - `APIActor object`

        - `type: optional "api_actor"`

          default: api_actor

        - `api_key_id: string`

        - `ip_address: string`

        - `user_agent: string`

      - `UserActor object`

        - `type: optional "user_actor"`

          default: user_actor

        - `email_address: string`

          format: email

        - `ip_address: string`

        - `user_agent: string`

        - `user_id: string`

      - `UnauthenticatedUserActor object`

        - `type: optional "unauthenticated_user_actor"`

          default: unauthenticated_user_actor

        - `ip_address: string`

        - `user_agent: string`

        - `unauthenticated_email_address: optional string or null`

          format: email

      - `AnthropicActor object`

        - `type: optional "anthropic_actor"`

          default: anthropic_actor

        - `email_address: optional string or null`

          format: email

      - `SystemActor object`

        Automated background processing performed by Anthropic systems, acting
        without a user or customer credential.

        - `type: optional "system_actor"`

          default: system_actor

        - `service: optional string or null`

          Name of the automated process that performed the action, when known.

      - `AgentActor object`

        An agent acting under its own identity rather than a user's.

        - `type: optional "agent_actor"`

          default: agent_actor

        - `agent_id: string`

          The agent's ID, such as "cagt_01HX...".

      - `AdminAPIKeyActor object`

        - `type: optional "admin_api_key_actor"`

          default: admin_api_key_actor

        - `admin_api_key_id: string`

        - `ip_address: string`

        - `user_agent: string`

      - `ServiceAccountActor object`

        - `type: optional "service_account_actor"`

          default: service_account_actor

        - `ip_address: string`

        - `service_account_id: string`

        - `user_agent: string`

      - `ScimDirectorySyncActor object`

        - `type: optional "scim_directory_sync_actor"`

          default: scim_directory_sync_actor

        - `directory_id: string`

        - `workos_event_id: string`

        - `idp_connection_type: optional string or null`

      - `FederatedIdentityActor object`

        A federated external workload authenticated via a verified OIDC token.

        Carries the verified issuer, subject, and audience claims from the
        presented JWT.

        - `type: optional "federated_identity_actor"`

          default: federated_identity_actor

        - `issuer: string`

        - `subject: string`

        - `audience: optional array of string`

        - `ip_address: optional string or null`

        - `user_agent: optional string or null`

      - `FederatedActor object`

        An external identity asserted by a trusted provider — a cloud-provider
        gateway or a customer-registered federation issuer — acting without an
        Anthropic-provisioned account or service account.

        - `type: optional "federated_actor"`

          default: federated_actor

        - `provider: Aws or Azure or Gcp or Oidc`

          - `Aws object`

            Asserting party: the AWS account the organization is bound to.

            - `type: optional "aws"`

              default: aws

            - `account_id: string`

            - `signed_principal: string`

              The AWS-signed ARN of the IAM principal that requested the token.

          - `Azure object`

            Asserting party: the Azure subscription the organization is bound to.

            - `type: optional "azure"`

              default: azure

            - `subscription_id: string`

          - `Gcp object`

            Asserting party: the GCP project the organization is bound to.

            - `type: optional "gcp"`

              default: gcp

            - `project_number: string`

          - `Oidc object`

            Asserting party: a customer-registered OIDC federation issuer.

            - `type: optional "oidc"`

              default: oidc

            - `issuer: optional string or null`

              The federation issuer's URL. Null when the presented credential failed verification.

        - `ip_address: optional string or null`

        - `subject: optional string or null`

          The provider's verified identifier for the caller; its form depends on the provider.

        - `user_agent: optional string or null`

      - `AttestedDeviceActor object`

        An attested mobile device authenticated via Apple App Attest.

        - `type: optional "attested_device_actor"`

          default: attested_device_actor

        - `external_client_id: string`

        - `kid_hash: string`

        - `ip_address: optional string or null`

        - `user_agent: optional string or null`

    - `credential_id: string`

      The credential that was updated, e.g. "apc_01HX...".

    - `display_name: string`

      The credential's display name after the update.

    - `host_constraint_truncated: boolean`

      Whether host_constraint was capped and omits some of the configured host name patterns.

    - `profile_id: string`

      The agent proxy profile the credential belongs to, e.g. "capp_01HX...".

    - `id: optional string`

      Unique identifier for the activity e.g. 'activity_abcd1234'

    - `authorization_basis: optional object or null`

      How the actor was authorized to update this credential.

      - `slack_channel_id: string`

        The Slack channel the credential's agent proxy profile is bound to, e.g. "C01ABC...".

      - `slack_enterprise_id: string`

        The Slack Enterprise Grid organization containing the workspace, e.g. "E01ABC...". Empty when the workspace does not belong to an Enterprise Grid organization.

      - `slack_team_id: string`

        The Slack workspace the credential's agent proxy profile is bound to, e.g. "T01ABC...".

      - `via_entitlement_leg: boolean`

        True when the actor's permission came from a custom role assigned in Roles & permissions. False when it came from a built-in Owner or Admin role.

      - `via_full_manage: boolean`

        True when the actor held the organization-wide Claude Tag management permission. False when the actor was instead authorized for the Slack channel identified below, either via the per-channel `claude_tag_channel:manage` permission or, when `via_account_assignment` is true, via a direct channel-manager assignment.

      - `granting_role_ids: optional array of string`

        The tagged IDs of the custom roles that granted the actor the per-channel `claude_tag_channel:manage` permission, e.g. "rbac_role_01HX...". Empty when `via_full_manage` is true (the actor was authorized by the organization-wide permission, so no per-channel role grant was evaluated) and when `via_account_assignment` is true (no role stands behind a direct assignment).

      - `via_account_assignment: optional boolean or null`

        True when the actor was authorized because an owner or admin assigned them directly as a manager of the Slack channel identified below (see ccr_channel_manager_added), rather than through a permission held via a role. When true, `via_full_manage` and `via_entitlement_leg` are false and `granting_role_ids` is empty. Absent on events recorded before direct channel-manager assignments existed; treat absence as false.

    - `created_at: optional string`

      When this activity occurred.

      format: date-time

    - `host_constraint: optional array of string`

      The host name patterns the credential may be sent to after the update, e.g. "api.example.com" or "*.example.com". Populated only when the update changed them. At most 100 entries are included; host_constraint_truncated indicates when the configured set is larger.

    - `organization_id: optional string or null`

      Organization ID this activity is associated with

    - `organization_uuid: optional string or null`

      Organization UUID where the activity occurred. Null when the activity is not tied to an organization (for example, login and logout events or calls to the Compliance API).

    - `updated_fields: optional array of string`

      Names of the settings included in the update: "display_name", "host_constraint".

  - `CcrAgentProxyDestinationCreated object`

    An agent proxy destination was created: a server to which a rule can send a session's allowed outbound requests in place of the host each request names.

    - `type: optional "ccr_agent_proxy_destination_created"`

      default: ccr_agent_proxy_destination_created

    - `actor: APIActor or UserActor or UnauthenticatedUserActor or 9 more`

      - `APIActor object`

        - `type: optional "api_actor"`

          default: api_actor

        - `api_key_id: string`

        - `ip_address: string`

        - `user_agent: string`

      - `UserActor object`

        - `type: optional "user_actor"`

          default: user_actor

        - `email_address: string`

          format: email

        - `ip_address: string`

        - `user_agent: string`

        - `user_id: string`

      - `UnauthenticatedUserActor object`

        - `type: optional "unauthenticated_user_actor"`

          default: unauthenticated_user_actor

        - `ip_address: string`

        - `user_agent: string`

        - `unauthenticated_email_address: optional string or null`

          format: email

      - `AnthropicActor object`

        - `type: optional "anthropic_actor"`

          default: anthropic_actor

        - `email_address: optional string or null`

          format: email

      - `SystemActor object`

        Automated background processing performed by Anthropic systems, acting
        without a user or customer credential.

        - `type: optional "system_actor"`

          default: system_actor

        - `service: optional string or null`

          Name of the automated process that performed the action, when known.

      - `AgentActor object`

        An agent acting under its own identity rather than a user's.

        - `type: optional "agent_actor"`

          default: agent_actor

        - `agent_id: string`

          The agent's ID, such as "cagt_01HX...".

      - `AdminAPIKeyActor object`

        - `type: optional "admin_api_key_actor"`

          default: admin_api_key_actor

        - `admin_api_key_id: string`

        - `ip_address: string`

        - `user_agent: string`

      - `ServiceAccountActor object`

        - `type: optional "service_account_actor"`

          default: service_account_actor

        - `ip_address: string`

        - `service_account_id: string`

        - `user_agent: string`

      - `ScimDirectorySyncActor object`

        - `type: optional "scim_directory_sync_actor"`

          default: scim_directory_sync_actor

        - `directory_id: string`

        - `workos_event_id: string`

        - `idp_connection_type: optional string or null`

      - `FederatedIdentityActor object`

        A federated external workload authenticated via a verified OIDC token.

        Carries the verified issuer, subject, and audience claims from the
        presented JWT.

        - `type: optional "federated_identity_actor"`

          default: federated_identity_actor

        - `issuer: string`

        - `subject: string`

        - `audience: optional array of string`

        - `ip_address: optional string or null`

        - `user_agent: optional string or null`

      - `FederatedActor object`

        An external identity asserted by a trusted provider — a cloud-provider
        gateway or a customer-registered federation issuer — acting without an
        Anthropic-provisioned account or service account.

        - `type: optional "federated_actor"`

          default: federated_actor

        - `provider: Aws or Azure or Gcp or Oidc`

          - `Aws object`

            Asserting party: the AWS account the organization is bound to.

            - `type: optional "aws"`

              default: aws

            - `account_id: string`

            - `signed_principal: string`

              The AWS-signed ARN of the IAM principal that requested the token.

          - `Azure object`

            Asserting party: the Azure subscription the organization is bound to.

            - `type: optional "azure"`

              default: azure

            - `subscription_id: string`

          - `Gcp object`

            Asserting party: the GCP project the organization is bound to.

            - `type: optional "gcp"`

              default: gcp

            - `project_number: string`

          - `Oidc object`

            Asserting party: a customer-registered OIDC federation issuer.

            - `type: optional "oidc"`

              default: oidc

            - `issuer: optional string or null`

              The federation issuer's URL. Null when the presented credential failed verification.

        - `ip_address: optional string or null`

        - `subject: optional string or null`

          The provider's verified identifier for the caller; its form depends on the provider.

        - `user_agent: optional string or null`

      - `AttestedDeviceActor object`

        An attested mobile device authenticated via Apple App Attest.

        - `type: optional "attested_device_actor"`

          default: attested_device_actor

        - `external_client_id: string`

        - `kid_hash: string`

        - `ip_address: optional string or null`

        - `user_agent: optional string or null`

    - `custom_ca_configured: boolean`

      Whether a certificate authority bundle is configured on the destination for checking its server certificate.

    - `destination_id: string`

      The destination that was created, e.g. "apd_01HX...".

    - `profile_id: string`

      The agent proxy profile the destination belongs to, e.g. "capp_01HX...".

    - `id: optional string`

      Unique identifier for the activity e.g. 'activity_abcd1234'

    - `client_tls_credential_id: optional string or null`

      The managed credential presented as the client certificate when connecting to the destination, e.g. "apc_01HX..."; unset when none is presented.

    - `created_at: optional string`

      When this activity occurred.

      format: date-time

    - `organization_id: optional string or null`

      Organization ID this activity is associated with

    - `organization_uuid: optional string or null`

      Organization UUID where the activity occurred. Null when the activity is not tied to an organization (for example, login and logout events or calls to the Compliance API).

  - `CcrAgentProxyDestinationDeleted object`

    An agent proxy destination was deleted.

    - `type: optional "ccr_agent_proxy_destination_deleted"`

      default: ccr_agent_proxy_destination_deleted

    - `actor: APIActor or UserActor or UnauthenticatedUserActor or 9 more`

      - `APIActor object`

        - `type: optional "api_actor"`

          default: api_actor

        - `api_key_id: string`

        - `ip_address: string`

        - `user_agent: string`

      - `UserActor object`

        - `type: optional "user_actor"`

          default: user_actor

        - `email_address: string`

          format: email

        - `ip_address: string`

        - `user_agent: string`

        - `user_id: string`

      - `UnauthenticatedUserActor object`

        - `type: optional "unauthenticated_user_actor"`

          default: unauthenticated_user_actor

        - `ip_address: string`

        - `user_agent: string`

        - `unauthenticated_email_address: optional string or null`

          format: email

      - `AnthropicActor object`

        - `type: optional "anthropic_actor"`

          default: anthropic_actor

        - `email_address: optional string or null`

          format: email

      - `SystemActor object`

        Automated background processing performed by Anthropic systems, acting
        without a user or customer credential.

        - `type: optional "system_actor"`

          default: system_actor

        - `service: optional string or null`

          Name of the automated process that performed the action, when known.

      - `AgentActor object`

        An agent acting under its own identity rather than a user's.

        - `type: optional "agent_actor"`

          default: agent_actor

        - `agent_id: string`

          The agent's ID, such as "cagt_01HX...".

      - `AdminAPIKeyActor object`

        - `type: optional "admin_api_key_actor"`

          default: admin_api_key_actor

        - `admin_api_key_id: string`

        - `ip_address: string`

        - `user_agent: string`

      - `ServiceAccountActor object`

        - `type: optional "service_account_actor"`

          default: service_account_actor

        - `ip_address: string`

        - `service_account_id: string`

        - `user_agent: string`

      - `ScimDirectorySyncActor object`

        - `type: optional "scim_directory_sync_actor"`

          default: scim_directory_sync_actor

        - `directory_id: string`

        - `workos_event_id: string`

        - `idp_connection_type: optional string or null`

      - `FederatedIdentityActor object`

        A federated external workload authenticated via a verified OIDC token.

        Carries the verified issuer, subject, and audience claims from the
        presented JWT.

        - `type: optional "federated_identity_actor"`

          default: federated_identity_actor

        - `issuer: string`

        - `subject: string`

        - `audience: optional array of string`

        - `ip_address: optional string or null`

        - `user_agent: optional string or null`

      - `FederatedActor object`

        An external identity asserted by a trusted provider — a cloud-provider
        gateway or a customer-registered federation issuer — acting without an
        Anthropic-provisioned account or service account.

        - `type: optional "federated_actor"`

          default: federated_actor

        - `provider: Aws or Azure or Gcp or Oidc`

          - `Aws object`

            Asserting party: the AWS account the organization is bound to.

            - `type: optional "aws"`

              default: aws

            - `account_id: string`

            - `signed_principal: string`

              The AWS-signed ARN of the IAM principal that requested the token.

          - `Azure object`

            Asserting party: the Azure subscription the organization is bound to.

            - `type: optional "azure"`

              default: azure

            - `subscription_id: string`

          - `Gcp object`

            Asserting party: the GCP project the organization is bound to.

            - `type: optional "gcp"`

              default: gcp

            - `project_number: string`

          - `Oidc object`

            Asserting party: a customer-registered OIDC federation issuer.

            - `type: optional "oidc"`

              default: oidc

            - `issuer: optional string or null`

              The federation issuer's URL. Null when the presented credential failed verification.

        - `ip_address: optional string or null`

        - `subject: optional string or null`

          The provider's verified identifier for the caller; its form depends on the provider.

        - `user_agent: optional string or null`

      - `AttestedDeviceActor object`

        An attested mobile device authenticated via Apple App Attest.

        - `type: optional "attested_device_actor"`

          default: attested_device_actor

        - `external_client_id: string`

        - `kid_hash: string`

        - `ip_address: optional string or null`

        - `user_agent: optional string or null`

    - `deleted_with_profile: boolean`

      True when this deletion happened as part of deleting the whole profile (profile_id names the deleted profile). At most one of deleted_with_profile / cascade_trigger_credential_id is set; both unset means a direct DeleteAgentProxyDestination call.

    - `destination_id: string`

      The destination that was deleted, e.g. "apd_01HX...".

    - `profile_id: string`

      The agent proxy profile the destination belonged to, e.g. "capp_01HX...".

    - `id: optional string`

      Unique identifier for the activity e.g. 'activity_abcd1234'

    - `cascade_trigger_credential_id: optional string or null`

      Set when this deletion was triggered by a cascading DeleteAgentProxyCredential (the destination's client_tls_credential was the deleted credential). Unset for a direct DeleteAgentProxyDestination call and for the profile-delete cascade (see deleted_with_profile).

    - `created_at: optional string`

      When this activity occurred.

      format: date-time

    - `organization_id: optional string or null`

      Organization ID this activity is associated with

    - `organization_uuid: optional string or null`

      Organization UUID where the activity occurred. Null when the activity is not tied to an organization (for example, login and logout events or calls to the Compliance API).

  - `CcrAgentProxyNetworkEventsListed object`

    A Claude Code network activity export was accessed for the given hour.

    - `type: optional "ccr_agent_proxy_network_events_listed"`

      default: ccr_agent_proxy_network_events_listed

    - `actor: APIActor or UserActor or UnauthenticatedUserActor or 9 more`

      - `APIActor object`

        - `type: optional "api_actor"`

          default: api_actor

        - `api_key_id: string`

        - `ip_address: string`

        - `user_agent: string`

      - `UserActor object`

        - `type: optional "user_actor"`

          default: user_actor

        - `email_address: string`

          format: email

        - `ip_address: string`

        - `user_agent: string`

        - `user_id: string`

      - `UnauthenticatedUserActor object`

        - `type: optional "unauthenticated_user_actor"`

          default: unauthenticated_user_actor

        - `ip_address: string`

        - `user_agent: string`

        - `unauthenticated_email_address: optional string or null`

          format: email

      - `AnthropicActor object`

        - `type: optional "anthropic_actor"`

          default: anthropic_actor

        - `email_address: optional string or null`

          format: email

      - `SystemActor object`

        Automated background processing performed by Anthropic systems, acting
        without a user or customer credential.

        - `type: optional "system_actor"`

          default: system_actor

        - `service: optional string or null`

          Name of the automated process that performed the action, when known.

      - `AgentActor object`

        An agent acting under its own identity rather than a user's.

        - `type: optional "agent_actor"`

          default: agent_actor

        - `agent_id: string`

          The agent's ID, such as "cagt_01HX...".

      - `AdminAPIKeyActor object`

        - `type: optional "admin_api_key_actor"`

          default: admin_api_key_actor

        - `admin_api_key_id: string`

        - `ip_address: string`

        - `user_agent: string`

      - `ServiceAccountActor object`

        - `type: optional "service_account_actor"`

          default: service_account_actor

        - `ip_address: string`

        - `service_account_id: string`

        - `user_agent: string`

      - `ScimDirectorySyncActor object`

        - `type: optional "scim_directory_sync_actor"`

          default: scim_directory_sync_actor

        - `directory_id: string`

        - `workos_event_id: string`

        - `idp_connection_type: optional string or null`

      - `FederatedIdentityActor object`

        A federated external workload authenticated via a verified OIDC token.

        Carries the verified issuer, subject, and audience claims from the
        presented JWT.

        - `type: optional "federated_identity_actor"`

          default: federated_identity_actor

        - `issuer: string`

        - `subject: string`

        - `audience: optional array of string`

        - `ip_address: optional string or null`

        - `user_agent: optional string or null`

      - `FederatedActor object`

        An external identity asserted by a trusted provider — a cloud-provider
        gateway or a customer-registered federation issuer — acting without an
        Anthropic-provisioned account or service account.

        - `type: optional "federated_actor"`

          default: federated_actor

        - `provider: Aws or Azure or Gcp or Oidc`

          - `Aws object`

            Asserting party: the AWS account the organization is bound to.

            - `type: optional "aws"`

              default: aws

            - `account_id: string`

            - `signed_principal: string`

              The AWS-signed ARN of the IAM principal that requested the token.

          - `Azure object`

            Asserting party: the Azure subscription the organization is bound to.

            - `type: optional "azure"`

              default: azure

            - `subscription_id: string`

          - `Gcp object`

            Asserting party: the GCP project the organization is bound to.

            - `type: optional "gcp"`

              default: gcp

            - `project_number: string`

          - `Oidc object`

            Asserting party: a customer-registered OIDC federation issuer.

            - `type: optional "oidc"`

              default: oidc

            - `issuer: optional string or null`

              The federation issuer's URL. Null when the presented credential failed verification.

        - `ip_address: optional string or null`

        - `subject: optional string or null`

          The provider's verified identifier for the caller; its form depends on the provider.

        - `user_agent: optional string or null`

      - `AttestedDeviceActor object`

        An attested mobile device authenticated via Apple App Attest.

        - `type: optional "attested_device_actor"`

          default: attested_device_actor

        - `external_client_id: string`

        - `kid_hash: string`

        - `ip_address: optional string or null`

        - `user_agent: optional string or null`

    - `failed: boolean`

      True when the export request did not complete successfully.

    - `id: optional string`

      Unique identifier for the activity e.g. 'activity_abcd1234'

    - `created_at: optional string`

      When this activity occurred.

      format: date-time

    - `hour: optional string or null`

      The UTC hour that was exported.

      format: date-time

    - `organization_id: optional string or null`

      Organization ID this activity is associated with

    - `organization_uuid: optional string or null`

      Organization UUID where the activity occurred. Null when the activity is not tied to an organization (for example, login and logout events or calls to the Compliance API).

  - `CcrAgentProxyProfileBound object`

    A Claude Code agent proxy profile was bound to a scope, applying its policy to Claude Code sessions in that scope.

    - `type: optional "ccr_agent_proxy_profile_bound"`

      default: ccr_agent_proxy_profile_bound

    - `actor: APIActor or UserActor or UnauthenticatedUserActor or 9 more`

      - `APIActor object`

        - `type: optional "api_actor"`

          default: api_actor

        - `api_key_id: string`

        - `ip_address: string`

        - `user_agent: string`

      - `UserActor object`

        - `type: optional "user_actor"`

          default: user_actor

        - `email_address: string`

          format: email

        - `ip_address: string`

        - `user_agent: string`

        - `user_id: string`

      - `UnauthenticatedUserActor object`

        - `type: optional "unauthenticated_user_actor"`

          default: unauthenticated_user_actor

        - `ip_address: string`

        - `user_agent: string`

        - `unauthenticated_email_address: optional string or null`

          format: email

      - `AnthropicActor object`

        - `type: optional "anthropic_actor"`

          default: anthropic_actor

        - `email_address: optional string or null`

          format: email

      - `SystemActor object`

        Automated background processing performed by Anthropic systems, acting
        without a user or customer credential.

        - `type: optional "system_actor"`

          default: system_actor

        - `service: optional string or null`

          Name of the automated process that performed the action, when known.

      - `AgentActor object`

        An agent acting under its own identity rather than a user's.

        - `type: optional "agent_actor"`

          default: agent_actor

        - `agent_id: string`

          The agent's ID, such as "cagt_01HX...".

      - `AdminAPIKeyActor object`

        - `type: optional "admin_api_key_actor"`

          default: admin_api_key_actor

        - `admin_api_key_id: string`

        - `ip_address: string`

        - `user_agent: string`

      - `ServiceAccountActor object`

        - `type: optional "service_account_actor"`

          default: service_account_actor

        - `ip_address: string`

        - `service_account_id: string`

        - `user_agent: string`

      - `ScimDirectorySyncActor object`

        - `type: optional "scim_directory_sync_actor"`

          default: scim_directory_sync_actor

        - `directory_id: string`

        - `workos_event_id: string`

        - `idp_connection_type: optional string or null`

      - `FederatedIdentityActor object`

        A federated external workload authenticated via a verified OIDC token.

        Carries the verified issuer, subject, and audience claims from the
        presented JWT.

        - `type: optional "federated_identity_actor"`

          default: federated_identity_actor

        - `issuer: string`

        - `subject: string`

        - `audience: optional array of string`

        - `ip_address: optional string or null`

        - `user_agent: optional string or null`

      - `FederatedActor object`

        An external identity asserted by a trusted provider — a cloud-provider
        gateway or a customer-registered federation issuer — acting without an
        Anthropic-provisioned account or service account.

        - `type: optional "federated_actor"`

          default: federated_actor

        - `provider: Aws or Azure or Gcp or Oidc`

          - `Aws object`

            Asserting party: the AWS account the organization is bound to.

            - `type: optional "aws"`

              default: aws

            - `account_id: string`

            - `signed_principal: string`

              The AWS-signed ARN of the IAM principal that requested the token.

          - `Azure object`

            Asserting party: the Azure subscription the organization is bound to.

            - `type: optional "azure"`

              default: azure

            - `subscription_id: string`

          - `Gcp object`

            Asserting party: the GCP project the organization is bound to.

            - `type: optional "gcp"`

              default: gcp

            - `project_number: string`

          - `Oidc object`

            Asserting party: a customer-registered OIDC federation issuer.

            - `type: optional "oidc"`

              default: oidc

            - `issuer: optional string or null`

              The federation issuer's URL. Null when the presented credential failed verification.

        - `ip_address: optional string or null`

        - `subject: optional string or null`

          The provider's verified identifier for the caller; its form depends on the provider.

        - `user_agent: optional string or null`

      - `AttestedDeviceActor object`

        An attested mobile device authenticated via Apple App Attest.

        - `type: optional "attested_device_actor"`

          default: attested_device_actor

        - `external_client_id: string`

        - `kid_hash: string`

        - `ip_address: optional string or null`

        - `user_agent: optional string or null`

    - `profile_id: string`

      The profile that was bound, e.g. "capp_01HX...".

    - `scope_id: string`

      The identifier of the scope the profile was bound to.

    - `scope_kind: string`

      The kind of scope the profile was bound to: "organization", "environment", "account", or "agent".

    - `id: optional string`

      Unique identifier for the activity e.g. 'activity_abcd1234'

    - `created_at: optional string`

      When this activity occurred.

      format: date-time

    - `organization_id: optional string or null`

      Organization ID this activity is associated with

    - `organization_uuid: optional string or null`

      Organization UUID where the activity occurred. Null when the activity is not tied to an organization (for example, login and logout events or calls to the Compliance API).

  - `CcrAgentProxyProfileCreated object`

    A Claude Code agent proxy profile was created. Agent proxy profiles are named, reusable bundles of access policy that administrators bind to parts of the organization.

    - `type: optional "ccr_agent_proxy_profile_created"`

      default: ccr_agent_proxy_profile_created

    - `actor: APIActor or UserActor or UnauthenticatedUserActor or 9 more`

      - `APIActor object`

        - `type: optional "api_actor"`

          default: api_actor

        - `api_key_id: string`

        - `ip_address: string`

        - `user_agent: string`

      - `UserActor object`

        - `type: optional "user_actor"`

          default: user_actor

        - `email_address: string`

          format: email

        - `ip_address: string`

        - `user_agent: string`

        - `user_id: string`

      - `UnauthenticatedUserActor object`

        - `type: optional "unauthenticated_user_actor"`

          default: unauthenticated_user_actor

        - `ip_address: string`

        - `user_agent: string`

        - `unauthenticated_email_address: optional string or null`

          format: email

      - `AnthropicActor object`

        - `type: optional "anthropic_actor"`

          default: anthropic_actor

        - `email_address: optional string or null`

          format: email

      - `SystemActor object`

        Automated background processing performed by Anthropic systems, acting
        without a user or customer credential.

        - `type: optional "system_actor"`

          default: system_actor

        - `service: optional string or null`

          Name of the automated process that performed the action, when known.

      - `AgentActor object`

        An agent acting under its own identity rather than a user's.

        - `type: optional "agent_actor"`

          default: agent_actor

        - `agent_id: string`

          The agent's ID, such as "cagt_01HX...".

      - `AdminAPIKeyActor object`

        - `type: optional "admin_api_key_actor"`

          default: admin_api_key_actor

        - `admin_api_key_id: string`

        - `ip_address: string`

        - `user_agent: string`

      - `ServiceAccountActor object`

        - `type: optional "service_account_actor"`

          default: service_account_actor

        - `ip_address: string`

        - `service_account_id: string`

        - `user_agent: string`

      - `ScimDirectorySyncActor object`

        - `type: optional "scim_directory_sync_actor"`

          default: scim_directory_sync_actor

        - `directory_id: string`

        - `workos_event_id: string`

        - `idp_connection_type: optional string or null`

      - `FederatedIdentityActor object`

        A federated external workload authenticated via a verified OIDC token.

        Carries the verified issuer, subject, and audience claims from the
        presented JWT.

        - `type: optional "federated_identity_actor"`

          default: federated_identity_actor

        - `issuer: string`

        - `subject: string`

        - `audience: optional array of string`

        - `ip_address: optional string or null`

        - `user_agent: optional string or null`

      - `FederatedActor object`

        An external identity asserted by a trusted provider — a cloud-provider
        gateway or a customer-registered federation issuer — acting without an
        Anthropic-provisioned account or service account.

        - `type: optional "federated_actor"`

          default: federated_actor

        - `provider: Aws or Azure or Gcp or Oidc`

          - `Aws object`

            Asserting party: the AWS account the organization is bound to.

            - `type: optional "aws"`

              default: aws

            - `account_id: string`

            - `signed_principal: string`

              The AWS-signed ARN of the IAM principal that requested the token.

          - `Azure object`

            Asserting party: the Azure subscription the organization is bound to.

            - `type: optional "azure"`

              default: azure

            - `subscription_id: string`

          - `Gcp object`

            Asserting party: the GCP project the organization is bound to.

            - `type: optional "gcp"`

              default: gcp

            - `project_number: string`

          - `Oidc object`

            Asserting party: a customer-registered OIDC federation issuer.

            - `type: optional "oidc"`

              default: oidc

            - `issuer: optional string or null`

              The federation issuer's URL. Null when the presented credential failed verification.

        - `ip_address: optional string or null`

        - `subject: optional string or null`

          The provider's verified identifier for the caller; its form depends on the provider.

        - `user_agent: optional string or null`

      - `AttestedDeviceActor object`

        An attested mobile device authenticated via Apple App Attest.

        - `type: optional "attested_device_actor"`

          default: attested_device_actor

        - `external_client_id: string`

        - `kid_hash: string`

        - `ip_address: optional string or null`

        - `user_agent: optional string or null`

    - `display_name: string`

      The profile's display name at creation time.

    - `profile_id: string`

      The profile that was created, e.g. "capp_01HX...".

    - `slug: string`

      The profile's URL-safe identifier, unique within the organization.

    - `id: optional string`

      Unique identifier for the activity e.g. 'activity_abcd1234'

    - `created_at: optional string`

      When this activity occurred.

      format: date-time

    - `github_access: optional array of object`

      The GitHub repository access the profile grants, one entry per GitHub App installation. Empty when the profile grants no GitHub access.

      - `access_mode: string`

        How repository access is granted: "none" (no access), "list" (exactly the repositories in repos, plus those in read_only_repo_ids for reading only), or "all" — a legacy value for policies created before per-repository grants were required; it can no longer be assigned.

      - `github_installation_id: number`

        The GitHub App installation the access applies to.

      - `repo_count: number`

        The total number of repositories the profile can read and write to, including any omitted from repos.

      - `repos_truncated: boolean`

        Whether repos was capped and omits some of the granted repositories.

      - `ghe_configuration_id: optional number or null`

        The GitHub host configuration this installation belongs to. Distinguishes installations with the same numeric installation ID across github.com and GitHub Enterprise Server hosts. Absent for github.com installations.

      - `read_only_repo_count: optional number or null`

        The total number of repositories the profile can read but not write to. Not included when there are none.

      - `read_only_repo_ids: optional array of number`

        The numeric GitHub repository IDs the profile can read but not write to. They are not in repos, repo_ids or repo_count. At most 100 IDs are included; read_only_repo_count is the full number.

      - `repo_ids: optional array of number`

        The numeric GitHub repository IDs the profile can read and write to, in the same order as repos (and subject to the same 100-entry cap). These IDs are the authoritative identity of the granted repositories — access is enforced against them, not against the display names in repos.

      - `repos: optional array of string`

        Repository names (owner/name) the profile can read and write to, populated when access_mode is "list". Names are display-only labels resolved when the event was recorded and may lag a repository rename; the entries in repo_ids are the authoritative identity of the granted repositories. A repository whose name is unavailable is listed as its numeric GitHub repository ID instead. At most 100 entries are included; repos_truncated indicates when the granted set is larger.

    - `organization_id: optional string or null`

      Organization ID this activity is associated with

    - `organization_uuid: optional string or null`

      Organization UUID where the activity occurred. Null when the activity is not tied to an organization (for example, login and logout events or calls to the Compliance API).

  - `CcrAgentProxyProfileDeleted object`

    A Claude Code agent proxy profile was deleted, removing its policy from everything it was bound to.

    - `type: optional "ccr_agent_proxy_profile_deleted"`

      default: ccr_agent_proxy_profile_deleted

    - `actor: APIActor or UserActor or UnauthenticatedUserActor or 9 more`

      - `APIActor object`

        - `type: optional "api_actor"`

          default: api_actor

        - `api_key_id: string`

        - `ip_address: string`

        - `user_agent: string`

      - `UserActor object`

        - `type: optional "user_actor"`

          default: user_actor

        - `email_address: string`

          format: email

        - `ip_address: string`

        - `user_agent: string`

        - `user_id: string`

      - `UnauthenticatedUserActor object`

        - `type: optional "unauthenticated_user_actor"`

          default: unauthenticated_user_actor

        - `ip_address: string`

        - `user_agent: string`

        - `unauthenticated_email_address: optional string or null`

          format: email

      - `AnthropicActor object`

        - `type: optional "anthropic_actor"`

          default: anthropic_actor

        - `email_address: optional string or null`

          format: email

      - `SystemActor object`

        Automated background processing performed by Anthropic systems, acting
        without a user or customer credential.

        - `type: optional "system_actor"`

          default: system_actor

        - `service: optional string or null`

          Name of the automated process that performed the action, when known.

      - `AgentActor object`

        An agent acting under its own identity rather than a user's.

        - `type: optional "agent_actor"`

          default: agent_actor

        - `agent_id: string`

          The agent's ID, such as "cagt_01HX...".

      - `AdminAPIKeyActor object`

        - `type: optional "admin_api_key_actor"`

          default: admin_api_key_actor

        - `admin_api_key_id: string`

        - `ip_address: string`

        - `user_agent: string`

      - `ServiceAccountActor object`

        - `type: optional "service_account_actor"`

          default: service_account_actor

        - `ip_address: string`

        - `service_account_id: string`

        - `user_agent: string`

      - `ScimDirectorySyncActor object`

        - `type: optional "scim_directory_sync_actor"`

          default: scim_directory_sync_actor

        - `directory_id: string`

        - `workos_event_id: string`

        - `idp_connection_type: optional string or null`

      - `FederatedIdentityActor object`

        A federated external workload authenticated via a verified OIDC token.

        Carries the verified issuer, subject, and audience claims from the
        presented JWT.

        - `type: optional "federated_identity_actor"`

          default: federated_identity_actor

        - `issuer: string`

        - `subject: string`

        - `audience: optional array of string`

        - `ip_address: optional string or null`

        - `user_agent: optional string or null`

      - `FederatedActor object`

        An external identity asserted by a trusted provider — a cloud-provider
        gateway or a customer-registered federation issuer — acting without an
        Anthropic-provisioned account or service account.

        - `type: optional "federated_actor"`

          default: federated_actor

        - `provider: Aws or Azure or Gcp or Oidc`

          - `Aws object`

            Asserting party: the AWS account the organization is bound to.

            - `type: optional "aws"`

              default: aws

            - `account_id: string`

            - `signed_principal: string`

              The AWS-signed ARN of the IAM principal that requested the token.

          - `Azure object`

            Asserting party: the Azure subscription the organization is bound to.

            - `type: optional "azure"`

              default: azure

            - `subscription_id: string`

          - `Gcp object`

            Asserting party: the GCP project the organization is bound to.

            - `type: optional "gcp"`

              default: gcp

            - `project_number: string`

          - `Oidc object`

            Asserting party: a customer-registered OIDC federation issuer.

            - `type: optional "oidc"`

              default: oidc

            - `issuer: optional string or null`

              The federation issuer's URL. Null when the presented credential failed verification.

        - `ip_address: optional string or null`

        - `subject: optional string or null`

          The provider's verified identifier for the caller; its form depends on the provider.

        - `user_agent: optional string or null`

      - `AttestedDeviceActor object`

        An attested mobile device authenticated via Apple App Attest.

        - `type: optional "attested_device_actor"`

          default: attested_device_actor

        - `external_client_id: string`

        - `kid_hash: string`

        - `ip_address: optional string or null`

        - `user_agent: optional string or null`

    - `deleted_credential_count: number`

      Number of credentials deleted together with the profile — deleting a profile also deletes the credentials attached to it. Each deleted credential additionally emits its own ccr_agent_proxy_credential_deleted activity, at most 100 per profile deletion. Best-effort: when deleted_credentials_unknown is true the count could not be determined and 0 here does not mean the profile had no credentials.

    - `deleted_credentials_unknown: boolean`

      Whether the number of credentials deleted with the profile could not be determined. When true, deleted_credential_count is 0 and no per-credential deletion activities were emitted, even though the deletion may have destroyed credentials.

    - `deleted_destination_count: number`

      Number of destinations deleted together with the profile. Each deleted destination additionally emits its own ccr_agent_proxy_destination_deleted activity with deleted_with_profile set, at most 100 per profile deletion. Best-effort: when deleted_destinations_unknown is true the count could not be determined and 0 here does not mean the profile had no destinations.

    - `deleted_destinations_unknown: boolean`

      Whether the number of destinations deleted with the profile could not be determined. Same semantics as deleted_credentials_unknown.

    - `deleted_rule_count: number`

      Number of rules deleted together with the profile. Each deleted rule additionally emits its own ccr_agent_proxy_rule_deleted activity with deleted_with_profile set, at most 100 per profile deletion. Best-effort: when deleted_rules_unknown is true the count could not be determined and 0 here does not mean the profile had no rules.

    - `deleted_rules_unknown: boolean`

      Whether the number of rules deleted with the profile could not be determined. Same semantics as deleted_credentials_unknown.

    - `profile_id: string`

      The profile that was deleted, e.g. "capp_01HX...".

    - `id: optional string`

      Unique identifier for the activity e.g. 'activity_abcd1234'

    - `created_at: optional string`

      When this activity occurred.

      format: date-time

    - `organization_id: optional string or null`

      Organization ID this activity is associated with

    - `organization_uuid: optional string or null`

      Organization UUID where the activity occurred. Null when the activity is not tied to an organization (for example, login and logout events or calls to the Compliance API).

  - `CcrAgentProxyProfileUnbound object`

    A Claude Code agent proxy profile was unbound from a scope, removing its policy from Claude Code sessions in that scope.

    - `type: optional "ccr_agent_proxy_profile_unbound"`

      default: ccr_agent_proxy_profile_unbound

    - `actor: APIActor or UserActor or UnauthenticatedUserActor or 9 more`

      - `APIActor object`

        - `type: optional "api_actor"`

          default: api_actor

        - `api_key_id: string`

        - `ip_address: string`

        - `user_agent: string`

      - `UserActor object`

        - `type: optional "user_actor"`

          default: user_actor

        - `email_address: string`

          format: email

        - `ip_address: string`

        - `user_agent: string`

        - `user_id: string`

      - `UnauthenticatedUserActor object`

        - `type: optional "unauthenticated_user_actor"`

          default: unauthenticated_user_actor

        - `ip_address: string`

        - `user_agent: string`

        - `unauthenticated_email_address: optional string or null`

          format: email

      - `AnthropicActor object`

        - `type: optional "anthropic_actor"`

          default: anthropic_actor

        - `email_address: optional string or null`

          format: email

      - `SystemActor object`

        Automated background processing performed by Anthropic systems, acting
        without a user or customer credential.

        - `type: optional "system_actor"`

          default: system_actor

        - `service: optional string or null`

          Name of the automated process that performed the action, when known.

      - `AgentActor object`

        An agent acting under its own identity rather than a user's.

        - `type: optional "agent_actor"`

          default: agent_actor

        - `agent_id: string`

          The agent's ID, such as "cagt_01HX...".

      - `AdminAPIKeyActor object`

        - `type: optional "admin_api_key_actor"`

          default: admin_api_key_actor

        - `admin_api_key_id: string`

        - `ip_address: string`

        - `user_agent: string`

      - `ServiceAccountActor object`

        - `type: optional "service_account_actor"`

          default: service_account_actor

        - `ip_address: string`

        - `service_account_id: string`

        - `user_agent: string`

      - `ScimDirectorySyncActor object`

        - `type: optional "scim_directory_sync_actor"`

          default: scim_directory_sync_actor

        - `directory_id: string`

        - `workos_event_id: string`

        - `idp_connection_type: optional string or null`

      - `FederatedIdentityActor object`

        A federated external workload authenticated via a verified OIDC token.

        Carries the verified issuer, subject, and audience claims from the
        presented JWT.

        - `type: optional "federated_identity_actor"`

          default: federated_identity_actor

        - `issuer: string`

        - `subject: string`

        - `audience: optional array of string`

        - `ip_address: optional string or null`

        - `user_agent: optional string or null`

      - `FederatedActor object`

        An external identity asserted by a trusted provider — a cloud-provider
        gateway or a customer-registered federation issuer — acting without an
        Anthropic-provisioned account or service account.

        - `type: optional "federated_actor"`

          default: federated_actor

        - `provider: Aws or Azure or Gcp or Oidc`

          - `Aws object`

            Asserting party: the AWS account the organization is bound to.

            - `type: optional "aws"`

              default: aws

            - `account_id: string`

            - `signed_principal: string`

              The AWS-signed ARN of the IAM principal that requested the token.

          - `Azure object`

            Asserting party: the Azure subscription the organization is bound to.

            - `type: optional "azure"`

              default: azure

            - `subscription_id: string`

          - `Gcp object`

            Asserting party: the GCP project the organization is bound to.

            - `type: optional "gcp"`

              default: gcp

            - `project_number: string`

          - `Oidc object`

            Asserting party: a customer-registered OIDC federation issuer.

            - `type: optional "oidc"`

              default: oidc

            - `issuer: optional string or null`

              The federation issuer's URL. Null when the presented credential failed verification.

        - `ip_address: optional string or null`

        - `subject: optional string or null`

          The provider's verified identifier for the caller; its form depends on the provider.

        - `user_agent: optional string or null`

      - `AttestedDeviceActor object`

        An attested mobile device authenticated via Apple App Attest.

        - `type: optional "attested_device_actor"`

          default: attested_device_actor

        - `external_client_id: string`

        - `kid_hash: string`

        - `ip_address: optional string or null`

        - `user_agent: optional string or null`

    - `profile_id: string`

      The profile that was unbound, e.g. "capp_01HX...".

    - `scope_id: string`

      The identifier of the scope the profile was unbound from.

    - `scope_kind: string`

      The kind of scope the profile was unbound from: "organization", "environment", "account", or "agent".

    - `id: optional string`

      Unique identifier for the activity e.g. 'activity_abcd1234'

    - `created_at: optional string`

      When this activity occurred.

      format: date-time

    - `organization_id: optional string or null`

      Organization ID this activity is associated with

    - `organization_uuid: optional string or null`

      Organization UUID where the activity occurred. Null when the activity is not tied to an organization (for example, login and logout events or calls to the Compliance API).

  - `CcrAgentProxyProfileUpdated object`

    A Claude Code agent proxy profile's configuration was updated.

    - `type: optional "ccr_agent_proxy_profile_updated"`

      default: ccr_agent_proxy_profile_updated

    - `actor: APIActor or UserActor or UnauthenticatedUserActor or 9 more`

      - `APIActor object`

        - `type: optional "api_actor"`

          default: api_actor

        - `api_key_id: string`

        - `ip_address: string`

        - `user_agent: string`

      - `UserActor object`

        - `type: optional "user_actor"`

          default: user_actor

        - `email_address: string`

          format: email

        - `ip_address: string`

        - `user_agent: string`

        - `user_id: string`

      - `UnauthenticatedUserActor object`

        - `type: optional "unauthenticated_user_actor"`

          default: unauthenticated_user_actor

        - `ip_address: string`

        - `user_agent: string`

        - `unauthenticated_email_address: optional string or null`

          format: email

      - `AnthropicActor object`

        - `type: optional "anthropic_actor"`

          default: anthropic_actor

        - `email_address: optional string or null`

          format: email

      - `SystemActor object`

        Automated background processing performed by Anthropic systems, acting
        without a user or customer credential.

        - `type: optional "system_actor"`

          default: system_actor

        - `service: optional string or null`

          Name of the automated process that performed the action, when known.

      - `AgentActor object`

        An agent acting under its own identity rather than a user's.

        - `type: optional "agent_actor"`

          default: agent_actor

        - `agent_id: string`

          The agent's ID, such as "cagt_01HX...".

      - `AdminAPIKeyActor object`

        - `type: optional "admin_api_key_actor"`

          default: admin_api_key_actor

        - `admin_api_key_id: string`

        - `ip_address: string`

        - `user_agent: string`

      - `ServiceAccountActor object`

        - `type: optional "service_account_actor"`

          default: service_account_actor

        - `ip_address: string`

        - `service_account_id: string`

        - `user_agent: string`

      - `ScimDirectorySyncActor object`

        - `type: optional "scim_directory_sync_actor"`

          default: scim_directory_sync_actor

        - `directory_id: string`

        - `workos_event_id: string`

        - `idp_connection_type: optional string or null`

      - `FederatedIdentityActor object`

        A federated external workload authenticated via a verified OIDC token.

        Carries the verified issuer, subject, and audience claims from the
        presented JWT.

        - `type: optional "federated_identity_actor"`

          default: federated_identity_actor

        - `issuer: string`

        - `subject: string`

        - `audience: optional array of string`

        - `ip_address: optional string or null`

        - `user_agent: optional string or null`

      - `FederatedActor object`

        An external identity asserted by a trusted provider — a cloud-provider
        gateway or a customer-registered federation issuer — acting without an
        Anthropic-provisioned account or service account.

        - `type: optional "federated_actor"`

          default: federated_actor

        - `provider: Aws or Azure or Gcp or Oidc`

          - `Aws object`

            Asserting party: the AWS account the organization is bound to.

            - `type: optional "aws"`

              default: aws

            - `account_id: string`

            - `signed_principal: string`

              The AWS-signed ARN of the IAM principal that requested the token.

          - `Azure object`

            Asserting party: the Azure subscription the organization is bound to.

            - `type: optional "azure"`

              default: azure

            - `subscription_id: string`

          - `Gcp object`

            Asserting party: the GCP project the organization is bound to.

            - `type: optional "gcp"`

              default: gcp

            - `project_number: string`

          - `Oidc object`

            Asserting party: a customer-registered OIDC federation issuer.

            - `type: optional "oidc"`

              default: oidc

            - `issuer: optional string or null`

              The federation issuer's URL. Null when the presented credential failed verification.

        - `ip_address: optional string or null`

        - `subject: optional string or null`

          The provider's verified identifier for the caller; its form depends on the provider.

        - `user_agent: optional string or null`

      - `AttestedDeviceActor object`

        An attested mobile device authenticated via Apple App Attest.

        - `type: optional "attested_device_actor"`

          default: attested_device_actor

        - `external_client_id: string`

        - `kid_hash: string`

        - `ip_address: optional string or null`

        - `user_agent: optional string or null`

    - `profile_id: string`

      The profile that was updated, e.g. "capp_01HX...".

    - `id: optional string`

      Unique identifier for the activity e.g. 'activity_abcd1234'

    - `created_at: optional string`

      When this activity occurred.

      format: date-time

    - `github_access_changes: optional array of object`

      How the profile's GitHub repository access changed, one entry per GitHub App installation whose access changed. Empty when the update did not change GitHub access.

      - `access_mode: string`

        How repository access is granted after the change: "none" (no access), "list" (access is restricted to an explicit repository list — repos_added/repos_removed carry this change's delta and repo_count the post-change total), or "all" — a legacy value for policies created before per-repository grants were required; it can no longer be assigned.

      - `github_installation_id: number`

        The GitHub App installation the change applies to.

      - `repo_count: number`

        The total number of repositories the profile can read and write to after the change.

      - `repos_truncated: boolean`

        Whether repos_added or repos_removed was capped and omits some of the changed repositories.

      - `ghe_configuration_id: optional number or null`

        The GitHub host configuration this installation belongs to. Distinguishes installations with the same numeric installation ID across github.com and GitHub Enterprise Server hosts. Absent for github.com installations.

      - `previous_access_mode: optional string or null`

        How repository access was granted before the change. Present only when the access mode changed.

      - `read_only_repo_count: optional number or null`

        The total number of repositories the profile can read but not write to after the change. Not included when there were none before or after the change, or when the number is not known.

      - `read_only_repo_ids_added: optional array of number`

        The numeric GitHub repository IDs that became read-only: the profile can now read them but not write to them. A repository it could write to before is also in repo_ids_removed, unless the access mode was "all". At most 100 IDs are included; read_only_repo_ids_truncated indicates when more changed.

      - `read_only_repo_ids_removed: optional array of number`

        The numeric GitHub repository IDs that are no longer read-only: the profile can now write to them, or can no longer read them. At most 100 IDs are included. Empty when read_only_repo_count is not included.

      - `read_only_repo_ids_truncated: optional boolean or null`

        Whether read_only_repo_ids_added or read_only_repo_ids_removed was capped and omits some of the changed repositories. Not included when read_only_repo_count is not.

      - `repo_ids_added: optional array of number`

        The numeric GitHub repository IDs of the added repositories, in the same order as repos_added (and subject to the same 100-entry cap). These IDs are the authoritative identity of the added repositories — access is enforced against them, not against the display names in repos_added.

      - `repo_ids_removed: optional array of number`

        The numeric GitHub repository IDs of the removed repositories, in the same order as repos_removed (and subject to the same 100-entry cap). These IDs are the authoritative identity of the removed repositories.

      - `repos_added: optional array of string`

        Repository names (owner/name) the profile can now read and write to. Names are display-only labels resolved when the event was recorded and may lag a repository rename; the entries in repo_ids_added are the authoritative identity of the added repositories. A repository whose name is unavailable is listed as its numeric GitHub repository ID instead. At most 100 entries are included; repos_truncated indicates when more were added. Empty when the change involves "all" access, which grants every repository regardless of any explicit list.

      - `repos_removed: optional array of string`

        Repository names (owner/name) the profile can no longer write to. Same rendering, cap, and "all" handling as repos_added; repo_ids_removed carries the authoritative identity of the removed repositories.

    - `organization_id: optional string or null`

      Organization ID this activity is associated with

    - `organization_uuid: optional string or null`

      Organization UUID where the activity occurred. Null when the activity is not tied to an organization (for example, login and logout events or calls to the Compliance API).

    - `plugin_ids_added: optional array of string`

      The plugins the update added to the profile, e.g. "plugin_01HX...", in sorted order. At most 100 entries are included; plugin_ids_incomplete indicates when the list may be incomplete. Empty when the update added no plugin. May also be empty for an organization that uses customer-managed encryption keys, or if that is not known.

    - `plugin_ids_incomplete: optional boolean or null`

      Whether plugin_ids_added or plugin_ids_removed may omit some of the changed plugins: a list was capped, a changed entry was not a plugin identifier, plugins were added automatically when a credential was connected, what changed could not be determined, or both lists were left empty because the organization uses customer-managed encryption keys or that is not known. False when the update did not set the profile's plugins. Events recorded before these fields existed do not include it.

    - `plugin_ids_removed: optional array of string`

      The plugins the update removed from the profile. Same order, cap, and empty cases as plugin_ids_added.

    - `updated_fields: optional array of string`

      Names of the configuration fields included in the update, e.g. "display_name", "github_installation_permissions".

  - `CcrAgentProxyProvisioningCredentialRejected object`

    An organization owner rejected a credential that a teammate submitted via an agent proxy provisioning link: the credential and its disabled rule were deleted and the link was revoked. The actor is the owner; the submitter is recorded for attribution.

    - `type: optional "ccr_agent_proxy_provisioning_credential_rejected"`

      default: ccr_agent_proxy_provisioning_credential_rejected

    - `actor: APIActor or UserActor or UnauthenticatedUserActor or 9 more`

      - `APIActor object`

        - `type: optional "api_actor"`

          default: api_actor

        - `api_key_id: string`

        - `ip_address: string`

        - `user_agent: string`

      - `UserActor object`

        - `type: optional "user_actor"`

          default: user_actor

        - `email_address: string`

          format: email

        - `ip_address: string`

        - `user_agent: string`

        - `user_id: string`

      - `UnauthenticatedUserActor object`

        - `type: optional "unauthenticated_user_actor"`

          default: unauthenticated_user_actor

        - `ip_address: string`

        - `user_agent: string`

        - `unauthenticated_email_address: optional string or null`

          format: email

      - `AnthropicActor object`

        - `type: optional "anthropic_actor"`

          default: anthropic_actor

        - `email_address: optional string or null`

          format: email

      - `SystemActor object`

        Automated background processing performed by Anthropic systems, acting
        without a user or customer credential.

        - `type: optional "system_actor"`

          default: system_actor

        - `service: optional string or null`

          Name of the automated process that performed the action, when known.

      - `AgentActor object`

        An agent acting under its own identity rather than a user's.

        - `type: optional "agent_actor"`

          default: agent_actor

        - `agent_id: string`

          The agent's ID, such as "cagt_01HX...".

      - `AdminAPIKeyActor object`

        - `type: optional "admin_api_key_actor"`

          default: admin_api_key_actor

        - `admin_api_key_id: string`

        - `ip_address: string`

        - `user_agent: string`

      - `ServiceAccountActor object`

        - `type: optional "service_account_actor"`

          default: service_account_actor

        - `ip_address: string`

        - `service_account_id: string`

        - `user_agent: string`

      - `ScimDirectorySyncActor object`

        - `type: optional "scim_directory_sync_actor"`

          default: scim_directory_sync_actor

        - `directory_id: string`

        - `workos_event_id: string`

        - `idp_connection_type: optional string or null`

      - `FederatedIdentityActor object`

        A federated external workload authenticated via a verified OIDC token.

        Carries the verified issuer, subject, and audience claims from the
        presented JWT.

        - `type: optional "federated_identity_actor"`

          default: federated_identity_actor

        - `issuer: string`

        - `subject: string`

        - `audience: optional array of string`

        - `ip_address: optional string or null`

        - `user_agent: optional string or null`

      - `FederatedActor object`

        An external identity asserted by a trusted provider — a cloud-provider
        gateway or a customer-registered federation issuer — acting without an
        Anthropic-provisioned account or service account.

        - `type: optional "federated_actor"`

          default: federated_actor

        - `provider: Aws or Azure or Gcp or Oidc`

          - `Aws object`

            Asserting party: the AWS account the organization is bound to.

            - `type: optional "aws"`

              default: aws

            - `account_id: string`

            - `signed_principal: string`

              The AWS-signed ARN of the IAM principal that requested the token.

          - `Azure object`

            Asserting party: the Azure subscription the organization is bound to.

            - `type: optional "azure"`

              default: azure

            - `subscription_id: string`

          - `Gcp object`

            Asserting party: the GCP project the organization is bound to.

            - `type: optional "gcp"`

              default: gcp

            - `project_number: string`

          - `Oidc object`

            Asserting party: a customer-registered OIDC federation issuer.

            - `type: optional "oidc"`

              default: oidc

            - `issuer: optional string or null`

              The federation issuer's URL. Null when the presented credential failed verification.

        - `ip_address: optional string or null`

        - `subject: optional string or null`

          The provider's verified identifier for the caller; its form depends on the provider.

        - `user_agent: optional string or null`

      - `AttestedDeviceActor object`

        An attested mobile device authenticated via Apple App Attest.

        - `type: optional "attested_device_actor"`

          default: attested_device_actor

        - `external_client_id: string`

        - `kid_hash: string`

        - `ip_address: optional string or null`

        - `user_agent: optional string or null`

    - `credential_id: string`

      The credential the member submitted, e.g. "apc_01HX...".

    - `link_id: string`

      The provisioning link's identifier.

    - `profile_id: string`

      The agent proxy profile the credential lived in, e.g. "capp_01HX...".

    - `rule_id: string`

      The disabled rule that was deleted alongside the credential, e.g. "apr_01HX...".

    - `submitted_by_user_id: string`

      The tagged account ID of the user who originally submitted the credential, e.g. "user_01HX...".

    - `id: optional string`

      Unique identifier for the activity e.g. 'activity_abcd1234'

    - `created_at: optional string`

      When this activity occurred.

      format: date-time

    - `organization_id: optional string or null`

      Organization ID this activity is associated with

    - `organization_uuid: optional string or null`

      Organization UUID where the activity occurred. Null when the activity is not tied to an organization (for example, login and logout events or calls to the Compliance API).

  - `CcrAgentProxyProvisioningLinkEnabled object`

    An organization owner enabled a credential that a teammate submitted via an agent proxy provisioning link: the disabled rule created at submission was switched to enforce, so the credential now takes traffic. The actor is the owner; the submitter is the actor on the prior ccr_agent_proxy_provisioning_link_submitted event.

    - `type: optional "ccr_agent_proxy_provisioning_link_enabled"`

      default: ccr_agent_proxy_provisioning_link_enabled

    - `actor: APIActor or UserActor or UnauthenticatedUserActor or 9 more`

      - `APIActor object`

        - `type: optional "api_actor"`

          default: api_actor

        - `api_key_id: string`

        - `ip_address: string`

        - `user_agent: string`

      - `UserActor object`

        - `type: optional "user_actor"`

          default: user_actor

        - `email_address: string`

          format: email

        - `ip_address: string`

        - `user_agent: string`

        - `user_id: string`

      - `UnauthenticatedUserActor object`

        - `type: optional "unauthenticated_user_actor"`

          default: unauthenticated_user_actor

        - `ip_address: string`

        - `user_agent: string`

        - `unauthenticated_email_address: optional string or null`

          format: email

      - `AnthropicActor object`

        - `type: optional "anthropic_actor"`

          default: anthropic_actor

        - `email_address: optional string or null`

          format: email

      - `SystemActor object`

        Automated background processing performed by Anthropic systems, acting
        without a user or customer credential.

        - `type: optional "system_actor"`

          default: system_actor

        - `service: optional string or null`

          Name of the automated process that performed the action, when known.

      - `AgentActor object`

        An agent acting under its own identity rather than a user's.

        - `type: optional "agent_actor"`

          default: agent_actor

        - `agent_id: string`

          The agent's ID, such as "cagt_01HX...".

      - `AdminAPIKeyActor object`

        - `type: optional "admin_api_key_actor"`

          default: admin_api_key_actor

        - `admin_api_key_id: string`

        - `ip_address: string`

        - `user_agent: string`

      - `ServiceAccountActor object`

        - `type: optional "service_account_actor"`

          default: service_account_actor

        - `ip_address: string`

        - `service_account_id: string`

        - `user_agent: string`

      - `ScimDirectorySyncActor object`

        - `type: optional "scim_directory_sync_actor"`

          default: scim_directory_sync_actor

        - `directory_id: string`

        - `workos_event_id: string`

        - `idp_connection_type: optional string or null`

      - `FederatedIdentityActor object`

        A federated external workload authenticated via a verified OIDC token.

        Carries the verified issuer, subject, and audience claims from the
        presented JWT.

        - `type: optional "federated_identity_actor"`

          default: federated_identity_actor

        - `issuer: string`

        - `subject: string`

        - `audience: optional array of string`

        - `ip_address: optional string or null`

        - `user_agent: optional string or null`

      - `FederatedActor object`

        An external identity asserted by a trusted provider — a cloud-provider
        gateway or a customer-registered federation issuer — acting without an
        Anthropic-provisioned account or service account.

        - `type: optional "federated_actor"`

          default: federated_actor

        - `provider: Aws or Azure or Gcp or Oidc`

          - `Aws object`

            Asserting party: the AWS account the organization is bound to.

            - `type: optional "aws"`

              default: aws

            - `account_id: string`

            - `signed_principal: string`

              The AWS-signed ARN of the IAM principal that requested the token.

          - `Azure object`

            Asserting party: the Azure subscription the organization is bound to.

            - `type: optional "azure"`

              default: azure

            - `subscription_id: string`

          - `Gcp object`

            Asserting party: the GCP project the organization is bound to.

            - `type: optional "gcp"`

              default: gcp

            - `project_number: string`

          - `Oidc object`

            Asserting party: a customer-registered OIDC federation issuer.

            - `type: optional "oidc"`

              default: oidc

            - `issuer: optional string or null`

              The federation issuer's URL. Null when the presented credential failed verification.

        - `ip_address: optional string or null`

        - `subject: optional string or null`

          The provider's verified identifier for the caller; its form depends on the provider.

        - `user_agent: optional string or null`

      - `AttestedDeviceActor object`

        An attested mobile device authenticated via Apple App Attest.

        - `type: optional "attested_device_actor"`

          default: attested_device_actor

        - `external_client_id: string`

        - `kid_hash: string`

        - `ip_address: optional string or null`

        - `user_agent: optional string or null`

    - `credential_id: string`

      The credential the member submitted, e.g. "apc_01HX...".

    - `link_id: string`

      The provisioning link's identifier.

    - `profile_id: string`

      The agent proxy profile the credential lives in, e.g. "capp_01HX...".

    - `rule_id: string`

      The rule that was flipped to enforce, e.g. "apr_01HX...".

    - `id: optional string`

      Unique identifier for the activity e.g. 'activity_abcd1234'

    - `created_at: optional string`

      When this activity occurred.

      format: date-time

    - `organization_id: optional string or null`

      Organization ID this activity is associated with

    - `organization_uuid: optional string or null`

      Organization UUID where the activity occurred. Null when the activity is not tied to an organization (for example, login and logout events or calls to the Compliance API).

  - `CcrAgentProxyProvisioningLinkGenerated object`

    An organization owner generated a one-time agent proxy credential provisioning link so a teammate can submit a credential into the target agent proxy profile without holding the owner role.

    - `type: optional "ccr_agent_proxy_provisioning_link_generated"`

      default: ccr_agent_proxy_provisioning_link_generated

    - `actor: APIActor or UserActor or UnauthenticatedUserActor or 9 more`

      - `APIActor object`

        - `type: optional "api_actor"`

          default: api_actor

        - `api_key_id: string`

        - `ip_address: string`

        - `user_agent: string`

      - `UserActor object`

        - `type: optional "user_actor"`

          default: user_actor

        - `email_address: string`

          format: email

        - `ip_address: string`

        - `user_agent: string`

        - `user_id: string`

      - `UnauthenticatedUserActor object`

        - `type: optional "unauthenticated_user_actor"`

          default: unauthenticated_user_actor

        - `ip_address: string`

        - `user_agent: string`

        - `unauthenticated_email_address: optional string or null`

          format: email

      - `AnthropicActor object`

        - `type: optional "anthropic_actor"`

          default: anthropic_actor

        - `email_address: optional string or null`

          format: email

      - `SystemActor object`

        Automated background processing performed by Anthropic systems, acting
        without a user or customer credential.

        - `type: optional "system_actor"`

          default: system_actor

        - `service: optional string or null`

          Name of the automated process that performed the action, when known.

      - `AgentActor object`

        An agent acting under its own identity rather than a user's.

        - `type: optional "agent_actor"`

          default: agent_actor

        - `agent_id: string`

          The agent's ID, such as "cagt_01HX...".

      - `AdminAPIKeyActor object`

        - `type: optional "admin_api_key_actor"`

          default: admin_api_key_actor

        - `admin_api_key_id: string`

        - `ip_address: string`

        - `user_agent: string`

      - `ServiceAccountActor object`

        - `type: optional "service_account_actor"`

          default: service_account_actor

        - `ip_address: string`

        - `service_account_id: string`

        - `user_agent: string`

      - `ScimDirectorySyncActor object`

        - `type: optional "scim_directory_sync_actor"`

          default: scim_directory_sync_actor

        - `directory_id: string`

        - `workos_event_id: string`

        - `idp_connection_type: optional string or null`

      - `FederatedIdentityActor object`

        A federated external workload authenticated via a verified OIDC token.

        Carries the verified issuer, subject, and audience claims from the
        presented JWT.

        - `type: optional "federated_identity_actor"`

          default: federated_identity_actor

        - `issuer: string`

        - `subject: string`

        - `audience: optional array of string`

        - `ip_address: optional string or null`

        - `user_agent: optional string or null`

      - `FederatedActor object`

        An external identity asserted by a trusted provider — a cloud-provider
        gateway or a customer-registered federation issuer — acting without an
        Anthropic-provisioned account or service account.

        - `type: optional "federated_actor"`

          default: federated_actor

        - `provider: Aws or Azure or Gcp or Oidc`

          - `Aws object`

            Asserting party: the AWS account the organization is bound to.

            - `type: optional "aws"`

              default: aws

            - `account_id: string`

            - `signed_principal: string`

              The AWS-signed ARN of the IAM principal that requested the token.

          - `Azure object`

            Asserting party: the Azure subscription the organization is bound to.

            - `type: optional "azure"`

              default: azure

            - `subscription_id: string`

          - `Gcp object`

            Asserting party: the GCP project the organization is bound to.

            - `type: optional "gcp"`

              default: gcp

            - `project_number: string`

          - `Oidc object`

            Asserting party: a customer-registered OIDC federation issuer.

            - `type: optional "oidc"`

              default: oidc

            - `issuer: optional string or null`

              The federation issuer's URL. Null when the presented credential failed verification.

        - `ip_address: optional string or null`

        - `subject: optional string or null`

          The provider's verified identifier for the caller; its form depends on the provider.

        - `user_agent: optional string or null`

      - `AttestedDeviceActor object`

        An attested mobile device authenticated via Apple App Attest.

        - `type: optional "attested_device_actor"`

          default: attested_device_actor

        - `external_client_id: string`

        - `kid_hash: string`

        - `ip_address: optional string or null`

        - `user_agent: optional string or null`

    - `link_id: string`

      The provisioning link's identifier. Correlation only; redemption requires an org-member session, so this is not a bearer credential.

    - `profile_id: string`

      The agent proxy profile the submitted credential will be created in, e.g. "capp_01HX...".

    - `id: optional string`

      Unique identifier for the activity e.g. 'activity_abcd1234'

    - `created_at: optional string`

      When this activity occurred.

      format: date-time

    - `organization_id: optional string or null`

      Organization ID this activity is associated with

    - `organization_uuid: optional string or null`

      Organization UUID where the activity occurred. Null when the activity is not tied to an organization (for example, login and logout events or calls to the Compliance API).

  - `CcrAgentProxyProvisioningLinkRevoked object`

    An organization owner revoked an unfilled agent proxy provisioning link.

    - `type: optional "ccr_agent_proxy_provisioning_link_revoked"`

      default: ccr_agent_proxy_provisioning_link_revoked

    - `actor: APIActor or UserActor or UnauthenticatedUserActor or 9 more`

      - `APIActor object`

        - `type: optional "api_actor"`

          default: api_actor

        - `api_key_id: string`

        - `ip_address: string`

        - `user_agent: string`

      - `UserActor object`

        - `type: optional "user_actor"`

          default: user_actor

        - `email_address: string`

          format: email

        - `ip_address: string`

        - `user_agent: string`

        - `user_id: string`

      - `UnauthenticatedUserActor object`

        - `type: optional "unauthenticated_user_actor"`

          default: unauthenticated_user_actor

        - `ip_address: string`

        - `user_agent: string`

        - `unauthenticated_email_address: optional string or null`

          format: email

      - `AnthropicActor object`

        - `type: optional "anthropic_actor"`

          default: anthropic_actor

        - `email_address: optional string or null`

          format: email

      - `SystemActor object`

        Automated background processing performed by Anthropic systems, acting
        without a user or customer credential.

        - `type: optional "system_actor"`

          default: system_actor

        - `service: optional string or null`

          Name of the automated process that performed the action, when known.

      - `AgentActor object`

        An agent acting under its own identity rather than a user's.

        - `type: optional "agent_actor"`

          default: agent_actor

        - `agent_id: string`

          The agent's ID, such as "cagt_01HX...".

      - `AdminAPIKeyActor object`

        - `type: optional "admin_api_key_actor"`

          default: admin_api_key_actor

        - `admin_api_key_id: string`

        - `ip_address: string`

        - `user_agent: string`

      - `ServiceAccountActor object`

        - `type: optional "service_account_actor"`

          default: service_account_actor

        - `ip_address: string`

        - `service_account_id: string`

        - `user_agent: string`

      - `ScimDirectorySyncActor object`

        - `type: optional "scim_directory_sync_actor"`

          default: scim_directory_sync_actor

        - `directory_id: string`

        - `workos_event_id: string`

        - `idp_connection_type: optional string or null`

      - `FederatedIdentityActor object`

        A federated external workload authenticated via a verified OIDC token.

        Carries the verified issuer, subject, and audience claims from the
        presented JWT.

        - `type: optional "federated_identity_actor"`

          default: federated_identity_actor

        - `issuer: string`

        - `subject: string`

        - `audience: optional array of string`

        - `ip_address: optional string or null`

        - `user_agent: optional string or null`

      - `FederatedActor object`

        An external identity asserted by a trusted provider — a cloud-provider
        gateway or a customer-registered federation issuer — acting without an
        Anthropic-provisioned account or service account.

        - `type: optional "federated_actor"`

          default: federated_actor

        - `provider: Aws or Azure or Gcp or Oidc`

          - `Aws object`

            Asserting party: the AWS account the organization is bound to.

            - `type: optional "aws"`

              default: aws

            - `account_id: string`

            - `signed_principal: string`

              The AWS-signed ARN of the IAM principal that requested the token.

          - `Azure object`

            Asserting party: the Azure subscription the organization is bound to.

            - `type: optional "azure"`

              default: azure

            - `subscription_id: string`

          - `Gcp object`

            Asserting party: the GCP project the organization is bound to.

            - `type: optional "gcp"`

              default: gcp

            - `project_number: string`

          - `Oidc object`

            Asserting party: a customer-registered OIDC federation issuer.

            - `type: optional "oidc"`

              default: oidc

            - `issuer: optional string or null`

              The federation issuer's URL. Null when the presented credential failed verification.

        - `ip_address: optional string or null`

        - `subject: optional string or null`

          The provider's verified identifier for the caller; its form depends on the provider.

        - `user_agent: optional string or null`

      - `AttestedDeviceActor object`

        An attested mobile device authenticated via Apple App Attest.

        - `type: optional "attested_device_actor"`

          default: attested_device_actor

        - `external_client_id: string`

        - `kid_hash: string`

        - `ip_address: optional string or null`

        - `user_agent: optional string or null`

    - `link_id: string`

      The provisioning link's identifier.

    - `profile_id: string`

      The agent proxy profile the link targeted, e.g. "capp_01HX...".

    - `id: optional string`

      Unique identifier for the activity e.g. 'activity_abcd1234'

    - `created_at: optional string`

      When this activity occurred.

      format: date-time

    - `organization_id: optional string or null`

      Organization ID this activity is associated with

    - `organization_uuid: optional string or null`

      Organization UUID where the activity occurred. Null when the activity is not tied to an organization (for example, login and logout events or calls to the Compliance API).

  - `CcrAgentProxyProvisioningLinkSubmitted object`

    A teammate submitted a credential via an agent proxy provisioning link. The credential and a disabled rule are created; the credential takes traffic only after an organization owner enables the submitted credential. This event records the link-mediated lifecycle; the credential itself additionally emits ccr_agent_proxy_credential_created.

    - `type: optional "ccr_agent_proxy_provisioning_link_submitted"`

      default: ccr_agent_proxy_provisioning_link_submitted

    - `actor: APIActor or UserActor or UnauthenticatedUserActor or 9 more`

      - `APIActor object`

        - `type: optional "api_actor"`

          default: api_actor

        - `api_key_id: string`

        - `ip_address: string`

        - `user_agent: string`

      - `UserActor object`

        - `type: optional "user_actor"`

          default: user_actor

        - `email_address: string`

          format: email

        - `ip_address: string`

        - `user_agent: string`

        - `user_id: string`

      - `UnauthenticatedUserActor object`

        - `type: optional "unauthenticated_user_actor"`

          default: unauthenticated_user_actor

        - `ip_address: string`

        - `user_agent: string`

        - `unauthenticated_email_address: optional string or null`

          format: email

      - `AnthropicActor object`

        - `type: optional "anthropic_actor"`

          default: anthropic_actor

        - `email_address: optional string or null`

          format: email

      - `SystemActor object`

        Automated background processing performed by Anthropic systems, acting
        without a user or customer credential.

        - `type: optional "system_actor"`

          default: system_actor

        - `service: optional string or null`

          Name of the automated process that performed the action, when known.

      - `AgentActor object`

        An agent acting under its own identity rather than a user's.

        - `type: optional "agent_actor"`

          default: agent_actor

        - `agent_id: string`

          The agent's ID, such as "cagt_01HX...".

      - `AdminAPIKeyActor object`

        - `type: optional "admin_api_key_actor"`

          default: admin_api_key_actor

        - `admin_api_key_id: string`

        - `ip_address: string`

        - `user_agent: string`

      - `ServiceAccountActor object`

        - `type: optional "service_account_actor"`

          default: service_account_actor

        - `ip_address: string`

        - `service_account_id: string`

        - `user_agent: string`

      - `ScimDirectorySyncActor object`

        - `type: optional "scim_directory_sync_actor"`

          default: scim_directory_sync_actor

        - `directory_id: string`

        - `workos_event_id: string`

        - `idp_connection_type: optional string or null`

      - `FederatedIdentityActor object`

        A federated external workload authenticated via a verified OIDC token.

        Carries the verified issuer, subject, and audience claims from the
        presented JWT.

        - `type: optional "federated_identity_actor"`

          default: federated_identity_actor

        - `issuer: string`

        - `subject: string`

        - `audience: optional array of string`

        - `ip_address: optional string or null`

        - `user_agent: optional string or null`

      - `FederatedActor object`

        An external identity asserted by a trusted provider — a cloud-provider
        gateway or a customer-registered federation issuer — acting without an
        Anthropic-provisioned account or service account.

        - `type: optional "federated_actor"`

          default: federated_actor

        - `provider: Aws or Azure or Gcp or Oidc`

          - `Aws object`

            Asserting party: the AWS account the organization is bound to.

            - `type: optional "aws"`

              default: aws

            - `account_id: string`

            - `signed_principal: string`

              The AWS-signed ARN of the IAM principal that requested the token.

          - `Azure object`

            Asserting party: the Azure subscription the organization is bound to.

            - `type: optional "azure"`

              default: azure

            - `subscription_id: string`

          - `Gcp object`

            Asserting party: the GCP project the organization is bound to.

            - `type: optional "gcp"`

              default: gcp

            - `project_number: string`

          - `Oidc object`

            Asserting party: a customer-registered OIDC federation issuer.

            - `type: optional "oidc"`

              default: oidc

            - `issuer: optional string or null`

              The federation issuer's URL. Null when the presented credential failed verification.

        - `ip_address: optional string or null`

        - `subject: optional string or null`

          The provider's verified identifier for the caller; its form depends on the provider.

        - `user_agent: optional string or null`

      - `AttestedDeviceActor object`

        An attested mobile device authenticated via Apple App Attest.

        - `type: optional "attested_device_actor"`

          default: attested_device_actor

        - `external_client_id: string`

        - `kid_hash: string`

        - `ip_address: optional string or null`

        - `user_agent: optional string or null`

    - `credential_id: string`

      The credential that was created, e.g. "apc_01HX...".

    - `credential_type: string`

      The kind of credential, e.g. "bearer" or "basic".

    - `link_id: string`

      The provisioning link's identifier.

    - `profile_id: string`

      The agent proxy profile the credential was created in, e.g. "capp_01HX...".

    - `id: optional string`

      Unique identifier for the activity e.g. 'activity_abcd1234'

    - `created_at: optional string`

      When this activity occurred.

      format: date-time

    - `host_constraint: optional array of string`

      The host name patterns the credential may be sent to.

    - `organization_id: optional string or null`

      Organization ID this activity is associated with

    - `organization_uuid: optional string or null`

      Organization UUID where the activity occurred. Null when the activity is not tied to an organization (for example, login and logout events or calls to the Compliance API).

  - `CcrAgentProxyRuleCreated object`

    An agent proxy rule was created. A rule decides what happens to a session's outbound requests that match it.

    - `type: optional "ccr_agent_proxy_rule_created"`

      default: ccr_agent_proxy_rule_created

    - `action: "allow" or "deny" or "require_approval" or "unspecified"`

      What the rule does with a matching request.

      - `"allow"`

      - `"deny"`

      - `"require_approval"`

      - `"unspecified"`

    - `actor: APIActor or UserActor or UnauthenticatedUserActor or 9 more`

      - `APIActor object`

        - `type: optional "api_actor"`

          default: api_actor

        - `api_key_id: string`

        - `ip_address: string`

        - `user_agent: string`

      - `UserActor object`

        - `type: optional "user_actor"`

          default: user_actor

        - `email_address: string`

          format: email

        - `ip_address: string`

        - `user_agent: string`

        - `user_id: string`

      - `UnauthenticatedUserActor object`

        - `type: optional "unauthenticated_user_actor"`

          default: unauthenticated_user_actor

        - `ip_address: string`

        - `user_agent: string`

        - `unauthenticated_email_address: optional string or null`

          format: email

      - `AnthropicActor object`

        - `type: optional "anthropic_actor"`

          default: anthropic_actor

        - `email_address: optional string or null`

          format: email

      - `SystemActor object`

        Automated background processing performed by Anthropic systems, acting
        without a user or customer credential.

        - `type: optional "system_actor"`

          default: system_actor

        - `service: optional string or null`

          Name of the automated process that performed the action, when known.

      - `AgentActor object`

        An agent acting under its own identity rather than a user's.

        - `type: optional "agent_actor"`

          default: agent_actor

        - `agent_id: string`

          The agent's ID, such as "cagt_01HX...".

      - `AdminAPIKeyActor object`

        - `type: optional "admin_api_key_actor"`

          default: admin_api_key_actor

        - `admin_api_key_id: string`

        - `ip_address: string`

        - `user_agent: string`

      - `ServiceAccountActor object`

        - `type: optional "service_account_actor"`

          default: service_account_actor

        - `ip_address: string`

        - `service_account_id: string`

        - `user_agent: string`

      - `ScimDirectorySyncActor object`

        - `type: optional "scim_directory_sync_actor"`

          default: scim_directory_sync_actor

        - `directory_id: string`

        - `workos_event_id: string`

        - `idp_connection_type: optional string or null`

      - `FederatedIdentityActor object`

        A federated external workload authenticated via a verified OIDC token.

        Carries the verified issuer, subject, and audience claims from the
        presented JWT.

        - `type: optional "federated_identity_actor"`

          default: federated_identity_actor

        - `issuer: string`

        - `subject: string`

        - `audience: optional array of string`

        - `ip_address: optional string or null`

        - `user_agent: optional string or null`

      - `FederatedActor object`

        An external identity asserted by a trusted provider — a cloud-provider
        gateway or a customer-registered federation issuer — acting without an
        Anthropic-provisioned account or service account.

        - `type: optional "federated_actor"`

          default: federated_actor

        - `provider: Aws or Azure or Gcp or Oidc`

          - `Aws object`

            Asserting party: the AWS account the organization is bound to.

            - `type: optional "aws"`

              default: aws

            - `account_id: string`

            - `signed_principal: string`

              The AWS-signed ARN of the IAM principal that requested the token.

          - `Azure object`

            Asserting party: the Azure subscription the organization is bound to.

            - `type: optional "azure"`

              default: azure

            - `subscription_id: string`

          - `Gcp object`

            Asserting party: the GCP project the organization is bound to.

            - `type: optional "gcp"`

              default: gcp

            - `project_number: string`

          - `Oidc object`

            Asserting party: a customer-registered OIDC federation issuer.

            - `type: optional "oidc"`

              default: oidc

            - `issuer: optional string or null`

              The federation issuer's URL. Null when the presented credential failed verification.

        - `ip_address: optional string or null`

        - `subject: optional string or null`

          The provider's verified identifier for the caller; its form depends on the provider.

        - `user_agent: optional string or null`

      - `AttestedDeviceActor object`

        An attested mobile device authenticated via Apple App Attest.

        - `type: optional "attested_device_actor"`

          default: attested_device_actor

        - `external_client_id: string`

        - `kid_hash: string`

        - `ip_address: optional string or null`

        - `user_agent: optional string or null`

    - `has_condition: boolean`

      Whether the rule carries a custom condition expression that further narrows the requests it matches beyond the host name patterns, ports, methods and paths.

    - `hosts_truncated: boolean`

      Whether hosts was capped and omits some of the configured host name patterns.

    - `injects_credential: boolean`

      Whether the rule adds a managed credential to the requests it allows.

    - `mode: "disabled" or "enforce" or "shadow" or "unspecified"`

      Whether the rule is enforced, only observed, or switched off.

      - `"disabled"`

      - `"enforce"`

      - `"shadow"`

      - `"unspecified"`

    - `path_pattern_count: number`

      How many request path patterns (prefixes or regular expressions) narrow the requests the rule matches; 0 when the rule matches every path.

    - `ports_truncated: boolean`

      Whether ports was capped and omits some of the configured ports.

    - `priority: number`

      Where the rule is evaluated among the profile's rules: a lower number is evaluated first, and the first matching rule decides the request.

    - `profile_id: string`

      The agent proxy profile the rule belongs to, e.g. "capp_01HX...".

    - `protocol: "http" or "mysql" or "postgres" or 3 more`

      The kind of connection the rule applies to.

      - `"http"`

      - `"mysql"`

      - `"postgres"`

      - `"ssh"`

      - `"tcp"`

      - `"unspecified"`

    - `rule_id: string`

      The rule that was created, e.g. "apr_01HX...".

    - `id: optional string`

      Unique identifier for the activity e.g. 'activity_abcd1234'

    - `created_at: optional string`

      When this activity occurred.

      format: date-time

    - `hosts: optional array of string`

      The host name patterns the rule matches, in canonical form (lowercase, internationalized names in their ASCII encoding), e.g. "api.example.com" or "*.example.com". At most 100 entries are included; hosts_truncated indicates when the configured set is larger.

    - `injected_credential_id: optional string or null`

      The managed credential the rule adds to the requests it allows, e.g. "apc_01HX...". Unset when the rule adds none.

    - `methods: optional array of string`

      The HTTP methods the rule matches, e.g. `GET`. Empty when the rule matches every method.

    - `mutation_kinds: optional array of "inject_credential" or "route_to" or "set_header" or 2 more`

      The kinds of change the rule makes to the requests it allows, each listed once.

      - `"inject_credential"`

      - `"route_to"`

      - `"set_header"`

      - `"strip_header"`

      - `"unspecified"`

    - `organization_id: optional string or null`

      Organization ID this activity is associated with

    - `organization_uuid: optional string or null`

      Organization UUID where the activity occurred. Null when the activity is not tied to an organization (for example, login and logout events or calls to the Compliance API).

    - `ports: optional array of number`

      The TCP ports the rule matches, e.g. 443. At most 100 entries are included; ports_truncated indicates when the configured set is larger.

    - `route_to_destination_id: optional string or null`

      The configured destination the rule sends allowed requests to instead of the host they name, e.g. "apd_01HX...". Unset when the rule reroutes nothing.

  - `CcrAgentProxyRuleDeleted object`

    An agent proxy rule was deleted.

    - `type: optional "ccr_agent_proxy_rule_deleted"`

      default: ccr_agent_proxy_rule_deleted

    - `actor: APIActor or UserActor or UnauthenticatedUserActor or 9 more`

      - `APIActor object`

        - `type: optional "api_actor"`

          default: api_actor

        - `api_key_id: string`

        - `ip_address: string`

        - `user_agent: string`

      - `UserActor object`

        - `type: optional "user_actor"`

          default: user_actor

        - `email_address: string`

          format: email

        - `ip_address: string`

        - `user_agent: string`

        - `user_id: string`

      - `UnauthenticatedUserActor object`

        - `type: optional "unauthenticated_user_actor"`

          default: unauthenticated_user_actor

        - `ip_address: string`

        - `user_agent: string`

        - `unauthenticated_email_address: optional string or null`

          format: email

      - `AnthropicActor object`

        - `type: optional "anthropic_actor"`

          default: anthropic_actor

        - `email_address: optional string or null`

          format: email

      - `SystemActor object`

        Automated background processing performed by Anthropic systems, acting
        without a user or customer credential.

        - `type: optional "system_actor"`

          default: system_actor

        - `service: optional string or null`

          Name of the automated process that performed the action, when known.

      - `AgentActor object`

        An agent acting under its own identity rather than a user's.

        - `type: optional "agent_actor"`

          default: agent_actor

        - `agent_id: string`

          The agent's ID, such as "cagt_01HX...".

      - `AdminAPIKeyActor object`

        - `type: optional "admin_api_key_actor"`

          default: admin_api_key_actor

        - `admin_api_key_id: string`

        - `ip_address: string`

        - `user_agent: string`

      - `ServiceAccountActor object`

        - `type: optional "service_account_actor"`

          default: service_account_actor

        - `ip_address: string`

        - `service_account_id: string`

        - `user_agent: string`

      - `ScimDirectorySyncActor object`

        - `type: optional "scim_directory_sync_actor"`

          default: scim_directory_sync_actor

        - `directory_id: string`

        - `workos_event_id: string`

        - `idp_connection_type: optional string or null`

      - `FederatedIdentityActor object`

        A federated external workload authenticated via a verified OIDC token.

        Carries the verified issuer, subject, and audience claims from the
        presented JWT.

        - `type: optional "federated_identity_actor"`

          default: federated_identity_actor

        - `issuer: string`

        - `subject: string`

        - `audience: optional array of string`

        - `ip_address: optional string or null`

        - `user_agent: optional string or null`

      - `FederatedActor object`

        An external identity asserted by a trusted provider — a cloud-provider
        gateway or a customer-registered federation issuer — acting without an
        Anthropic-provisioned account or service account.

        - `type: optional "federated_actor"`

          default: federated_actor

        - `provider: Aws or Azure or Gcp or Oidc`

          - `Aws object`

            Asserting party: the AWS account the organization is bound to.

            - `type: optional "aws"`

              default: aws

            - `account_id: string`

            - `signed_principal: string`

              The AWS-signed ARN of the IAM principal that requested the token.

          - `Azure object`

            Asserting party: the Azure subscription the organization is bound to.

            - `type: optional "azure"`

              default: azure

            - `subscription_id: string`

          - `Gcp object`

            Asserting party: the GCP project the organization is bound to.

            - `type: optional "gcp"`

              default: gcp

            - `project_number: string`

          - `Oidc object`

            Asserting party: a customer-registered OIDC federation issuer.

            - `type: optional "oidc"`

              default: oidc

            - `issuer: optional string or null`

              The federation issuer's URL. Null when the presented credential failed verification.

        - `ip_address: optional string or null`

        - `subject: optional string or null`

          The provider's verified identifier for the caller; its form depends on the provider.

        - `user_agent: optional string or null`

      - `AttestedDeviceActor object`

        An attested mobile device authenticated via Apple App Attest.

        - `type: optional "attested_device_actor"`

          default: attested_device_actor

        - `external_client_id: string`

        - `kid_hash: string`

        - `ip_address: optional string or null`

        - `user_agent: optional string or null`

    - `deleted_with_profile: boolean`

      True when this deletion happened as part of deleting the whole profile (profile_id names the deleted profile). At most one of deleted_with_profile / cascade_trigger_credential_id is set; both unset means a direct DeleteAgentProxyRule call or a provisioning-link reject (RejectAgentProxyProvisionedCredential) — the reject case also emits CcrAgentProxyProvisioningCredentialRejected with the same rule_id in the same batch.

    - `profile_id: string`

      The agent proxy profile the rule belonged to, e.g. "capp_01HX...".

    - `rule_id: string`

      The rule that was deleted, e.g. "apr_01HX...".

    - `id: optional string`

      Unique identifier for the activity e.g. 'activity_abcd1234'

    - `cascade_trigger_credential_id: optional string or null`

      Set when this deletion was triggered by a cascading DeleteAgentProxyCredential (the rule inject_credential-referenced the deleted credential). Unset for a direct DeleteAgentProxyRule call, for the profile-delete cascade (see deleted_with_profile), and for a provisioning-link reject that removed the provisioned rule.

    - `created_at: optional string`

      When this activity occurred.

      format: date-time

    - `organization_id: optional string or null`

      Organization ID this activity is associated with

    - `organization_uuid: optional string or null`

      Organization UUID where the activity occurred. Null when the activity is not tied to an organization (for example, login and logout events or calls to the Compliance API).

  - `CcrAgentProxyRuleUpdated object`

    An agent proxy rule was updated. An update replaces everything the rule matches and does, so the host name patterns here are the rule's complete set after the update.

    - `type: optional "ccr_agent_proxy_rule_updated"`

      default: ccr_agent_proxy_rule_updated

    - `action: "allow" or "deny" or "require_approval" or "unspecified"`

      What the rule does with a matching request.

      - `"allow"`

      - `"deny"`

      - `"require_approval"`

      - `"unspecified"`

    - `actor: APIActor or UserActor or UnauthenticatedUserActor or 9 more`

      - `APIActor object`

        - `type: optional "api_actor"`

          default: api_actor

        - `api_key_id: string`

        - `ip_address: string`

        - `user_agent: string`

      - `UserActor object`

        - `type: optional "user_actor"`

          default: user_actor

        - `email_address: string`

          format: email

        - `ip_address: string`

        - `user_agent: string`

        - `user_id: string`

      - `UnauthenticatedUserActor object`

        - `type: optional "unauthenticated_user_actor"`

          default: unauthenticated_user_actor

        - `ip_address: string`

        - `user_agent: string`

        - `unauthenticated_email_address: optional string or null`

          format: email

      - `AnthropicActor object`

        - `type: optional "anthropic_actor"`

          default: anthropic_actor

        - `email_address: optional string or null`

          format: email

      - `SystemActor object`

        Automated background processing performed by Anthropic systems, acting
        without a user or customer credential.

        - `type: optional "system_actor"`

          default: system_actor

        - `service: optional string or null`

          Name of the automated process that performed the action, when known.

      - `AgentActor object`

        An agent acting under its own identity rather than a user's.

        - `type: optional "agent_actor"`

          default: agent_actor

        - `agent_id: string`

          The agent's ID, such as "cagt_01HX...".

      - `AdminAPIKeyActor object`

        - `type: optional "admin_api_key_actor"`

          default: admin_api_key_actor

        - `admin_api_key_id: string`

        - `ip_address: string`

        - `user_agent: string`

      - `ServiceAccountActor object`

        - `type: optional "service_account_actor"`

          default: service_account_actor

        - `ip_address: string`

        - `service_account_id: string`

        - `user_agent: string`

      - `ScimDirectorySyncActor object`

        - `type: optional "scim_directory_sync_actor"`

          default: scim_directory_sync_actor

        - `directory_id: string`

        - `workos_event_id: string`

        - `idp_connection_type: optional string or null`

      - `FederatedIdentityActor object`

        A federated external workload authenticated via a verified OIDC token.

        Carries the verified issuer, subject, and audience claims from the
        presented JWT.

        - `type: optional "federated_identity_actor"`

          default: federated_identity_actor

        - `issuer: string`

        - `subject: string`

        - `audience: optional array of string`

        - `ip_address: optional string or null`

        - `user_agent: optional string or null`

      - `FederatedActor object`

        An external identity asserted by a trusted provider — a cloud-provider
        gateway or a customer-registered federation issuer — acting without an
        Anthropic-provisioned account or service account.

        - `type: optional "federated_actor"`

          default: federated_actor

        - `provider: Aws or Azure or Gcp or Oidc`

          - `Aws object`

            Asserting party: the AWS account the organization is bound to.

            - `type: optional "aws"`

              default: aws

            - `account_id: string`

            - `signed_principal: string`

              The AWS-signed ARN of the IAM principal that requested the token.

          - `Azure object`

            Asserting party: the Azure subscription the organization is bound to.

            - `type: optional "azure"`

              default: azure

            - `subscription_id: string`

          - `Gcp object`

            Asserting party: the GCP project the organization is bound to.

            - `type: optional "gcp"`

              default: gcp

            - `project_number: string`

          - `Oidc object`

            Asserting party: a customer-registered OIDC federation issuer.

            - `type: optional "oidc"`

              default: oidc

            - `issuer: optional string or null`

              The federation issuer's URL. Null when the presented credential failed verification.

        - `ip_address: optional string or null`

        - `subject: optional string or null`

          The provider's verified identifier for the caller; its form depends on the provider.

        - `user_agent: optional string or null`

      - `AttestedDeviceActor object`

        An attested mobile device authenticated via Apple App Attest.

        - `type: optional "attested_device_actor"`

          default: attested_device_actor

        - `external_client_id: string`

        - `kid_hash: string`

        - `ip_address: optional string or null`

        - `user_agent: optional string or null`

    - `has_condition: boolean`

      Whether the rule carries a custom condition expression that further narrows the requests it matches beyond the host name patterns, ports, methods and paths.

    - `hosts_truncated: boolean`

      Whether hosts was capped and omits some of the configured host name patterns.

    - `injects_credential: boolean`

      Whether the rule adds a managed credential to the requests it allows.

    - `mode: "disabled" or "enforce" or "shadow" or "unspecified"`

      Whether the rule is enforced, only observed, or switched off.

      - `"disabled"`

      - `"enforce"`

      - `"shadow"`

      - `"unspecified"`

    - `path_pattern_count: number`

      How many request path patterns (prefixes or regular expressions) narrow the requests the rule matches after the update; 0 when the rule matches every path.

    - `ports_truncated: boolean`

      Whether ports was capped and omits some of the configured ports.

    - `priority: number`

      Where the rule is evaluated among the profile's rules: a lower number is evaluated first, and the first matching rule decides the request.

    - `profile_id: string`

      The agent proxy profile the rule belongs to, e.g. "capp_01HX...".

    - `protocol: "http" or "mysql" or "postgres" or 3 more`

      The kind of connection the rule applies to.

      - `"http"`

      - `"mysql"`

      - `"postgres"`

      - `"ssh"`

      - `"tcp"`

      - `"unspecified"`

    - `rule_id: string`

      The rule that was updated, e.g. "apr_01HX...".

    - `version: number`

      The rule's version after the update; it increases by one on every update.

    - `id: optional string`

      Unique identifier for the activity e.g. 'activity_abcd1234'

    - `created_at: optional string`

      When this activity occurred.

      format: date-time

    - `hosts: optional array of string`

      The host name patterns the rule matches after the update, in canonical form (lowercase, internationalized names in their ASCII encoding). At most 100 entries are included; hosts_truncated indicates when the configured set is larger.

    - `injected_credential_id: optional string or null`

      The managed credential the rule adds to the requests it allows, e.g. "apc_01HX...". Unset when the rule adds none.

    - `methods: optional array of string`

      The HTTP methods the rule matches after the update, e.g. `GET`. Empty when the rule matches every method.

    - `mutation_kinds: optional array of "inject_credential" or "route_to" or "set_header" or 2 more`

      The kinds of change the rule makes to the requests it allows after the update, each listed once.

      - `"inject_credential"`

      - `"route_to"`

      - `"set_header"`

      - `"strip_header"`

      - `"unspecified"`

    - `organization_id: optional string or null`

      Organization ID this activity is associated with

    - `organization_uuid: optional string or null`

      Organization UUID where the activity occurred. Null when the activity is not tied to an organization (for example, login and logout events or calls to the Compliance API).

    - `ports: optional array of number`

      The TCP ports the rule matches, e.g. 443. At most 100 entries are included; ports_truncated indicates when the configured set is larger.

    - `route_to_destination_id: optional string or null`

      The configured destination the rule sends allowed requests to instead of the host they name, e.g. "apd_01HX...". Unset when the rule reroutes nothing.

  - `CcrAgentSlackAccessScopeCreated object`

    A Claude Code agent was granted access to read or write in an additional Slack channel beyond the one it is assigned to.

    - `type: optional "ccr_agent_slack_access_scope_created"`

      default: ccr_agent_slack_access_scope_created

    - `actor: APIActor or UserActor or UnauthenticatedUserActor or 9 more`

      - `APIActor object`

        - `type: optional "api_actor"`

          default: api_actor

        - `api_key_id: string`

        - `ip_address: string`

        - `user_agent: string`

      - `UserActor object`

        - `type: optional "user_actor"`

          default: user_actor

        - `email_address: string`

          format: email

        - `ip_address: string`

        - `user_agent: string`

        - `user_id: string`

      - `UnauthenticatedUserActor object`

        - `type: optional "unauthenticated_user_actor"`

          default: unauthenticated_user_actor

        - `ip_address: string`

        - `user_agent: string`

        - `unauthenticated_email_address: optional string or null`

          format: email

      - `AnthropicActor object`

        - `type: optional "anthropic_actor"`

          default: anthropic_actor

        - `email_address: optional string or null`

          format: email

      - `SystemActor object`

        Automated background processing performed by Anthropic systems, acting
        without a user or customer credential.

        - `type: optional "system_actor"`

          default: system_actor

        - `service: optional string or null`

          Name of the automated process that performed the action, when known.

      - `AgentActor object`

        An agent acting under its own identity rather than a user's.

        - `type: optional "agent_actor"`

          default: agent_actor

        - `agent_id: string`

          The agent's ID, such as "cagt_01HX...".

      - `AdminAPIKeyActor object`

        - `type: optional "admin_api_key_actor"`

          default: admin_api_key_actor

        - `admin_api_key_id: string`

        - `ip_address: string`

        - `user_agent: string`

      - `ServiceAccountActor object`

        - `type: optional "service_account_actor"`

          default: service_account_actor

        - `ip_address: string`

        - `service_account_id: string`

        - `user_agent: string`

      - `ScimDirectorySyncActor object`

        - `type: optional "scim_directory_sync_actor"`

          default: scim_directory_sync_actor

        - `directory_id: string`

        - `workos_event_id: string`

        - `idp_connection_type: optional string or null`

      - `FederatedIdentityActor object`

        A federated external workload authenticated via a verified OIDC token.

        Carries the verified issuer, subject, and audience claims from the
        presented JWT.

        - `type: optional "federated_identity_actor"`

          default: federated_identity_actor

        - `issuer: string`

        - `subject: string`

        - `audience: optional array of string`

        - `ip_address: optional string or null`

        - `user_agent: optional string or null`

      - `FederatedActor object`

        An external identity asserted by a trusted provider — a cloud-provider
        gateway or a customer-registered federation issuer — acting without an
        Anthropic-provisioned account or service account.

        - `type: optional "federated_actor"`

          default: federated_actor

        - `provider: Aws or Azure or Gcp or Oidc`

          - `Aws object`

            Asserting party: the AWS account the organization is bound to.

            - `type: optional "aws"`

              default: aws

            - `account_id: string`

            - `signed_principal: string`

              The AWS-signed ARN of the IAM principal that requested the token.

          - `Azure object`

            Asserting party: the Azure subscription the organization is bound to.

            - `type: optional "azure"`

              default: azure

            - `subscription_id: string`

          - `Gcp object`

            Asserting party: the GCP project the organization is bound to.

            - `type: optional "gcp"`

              default: gcp

            - `project_number: string`

          - `Oidc object`

            Asserting party: a customer-registered OIDC federation issuer.

            - `type: optional "oidc"`

              default: oidc

            - `issuer: optional string or null`

              The federation issuer's URL. Null when the presented credential failed verification.

        - `ip_address: optional string or null`

        - `subject: optional string or null`

          The provider's verified identifier for the caller; its form depends on the provider.

        - `user_agent: optional string or null`

      - `AttestedDeviceActor object`

        An attested mobile device authenticated via Apple App Attest.

        - `type: optional "attested_device_actor"`

          default: attested_device_actor

        - `external_client_id: string`

        - `kid_hash: string`

        - `ip_address: optional string or null`

        - `user_agent: optional string or null`

    - `agent_id: string`

      The agent that was granted access, e.g. "cagt_01HX...".

    - `can_write: boolean`

      Whether the grant includes permission to post messages in the channel, in addition to reading it.

    - `slack_channel_id: string`

      The Slack channel the agent was granted access to, e.g. "C01ABC...". Empty when the grant covers the entire workspace.

    - `slack_team_id: string`

      The Slack workspace containing the channel, e.g. "T01ABC...".

    - `id: optional string`

      Unique identifier for the activity e.g. 'activity_abcd1234'

    - `created_at: optional string`

      When this activity occurred.

      format: date-time

    - `organization_id: optional string or null`

      Organization ID this activity is associated with

    - `organization_uuid: optional string or null`

      Organization UUID where the activity occurred. Null when the activity is not tied to an organization (for example, login and logout events or calls to the Compliance API).

  - `CcrAgentSlackAccessScopeDeleted object`

    A Claude Code agent's access to an additional Slack channel was revoked.

    - `type: optional "ccr_agent_slack_access_scope_deleted"`

      default: ccr_agent_slack_access_scope_deleted

    - `actor: APIActor or UserActor or UnauthenticatedUserActor or 9 more`

      - `APIActor object`

        - `type: optional "api_actor"`

          default: api_actor

        - `api_key_id: string`

        - `ip_address: string`

        - `user_agent: string`

      - `UserActor object`

        - `type: optional "user_actor"`

          default: user_actor

        - `email_address: string`

          format: email

        - `ip_address: string`

        - `user_agent: string`

        - `user_id: string`

      - `UnauthenticatedUserActor object`

        - `type: optional "unauthenticated_user_actor"`

          default: unauthenticated_user_actor

        - `ip_address: string`

        - `user_agent: string`

        - `unauthenticated_email_address: optional string or null`

          format: email

      - `AnthropicActor object`

        - `type: optional "anthropic_actor"`

          default: anthropic_actor

        - `email_address: optional string or null`

          format: email

      - `SystemActor object`

        Automated background processing performed by Anthropic systems, acting
        without a user or customer credential.

        - `type: optional "system_actor"`

          default: system_actor

        - `service: optional string or null`

          Name of the automated process that performed the action, when known.

      - `AgentActor object`

        An agent acting under its own identity rather than a user's.

        - `type: optional "agent_actor"`

          default: agent_actor

        - `agent_id: string`

          The agent's ID, such as "cagt_01HX...".

      - `AdminAPIKeyActor object`

        - `type: optional "admin_api_key_actor"`

          default: admin_api_key_actor

        - `admin_api_key_id: string`

        - `ip_address: string`

        - `user_agent: string`

      - `ServiceAccountActor object`

        - `type: optional "service_account_actor"`

          default: service_account_actor

        - `ip_address: string`

        - `service_account_id: string`

        - `user_agent: string`

      - `ScimDirectorySyncActor object`

        - `type: optional "scim_directory_sync_actor"`

          default: scim_directory_sync_actor

        - `directory_id: string`

        - `workos_event_id: string`

        - `idp_connection_type: optional string or null`

      - `FederatedIdentityActor object`

        A federated external workload authenticated via a verified OIDC token.

        Carries the verified issuer, subject, and audience claims from the
        presented JWT.

        - `type: optional "federated_identity_actor"`

          default: federated_identity_actor

        - `issuer: string`

        - `subject: string`

        - `audience: optional array of string`

        - `ip_address: optional string or null`

        - `user_agent: optional string or null`

      - `FederatedActor object`

        An external identity asserted by a trusted provider — a cloud-provider
        gateway or a customer-registered federation issuer — acting without an
        Anthropic-provisioned account or service account.

        - `type: optional "federated_actor"`

          default: federated_actor

        - `provider: Aws or Azure or Gcp or Oidc`

          - `Aws object`

            Asserting party: the AWS account the organization is bound to.

            - `type: optional "aws"`

              default: aws

            - `account_id: string`

            - `signed_principal: string`

              The AWS-signed ARN of the IAM principal that requested the token.

          - `Azure object`

            Asserting party: the Azure subscription the organization is bound to.

            - `type: optional "azure"`

              default: azure

            - `subscription_id: string`

          - `Gcp object`

            Asserting party: the GCP project the organization is bound to.

            - `type: optional "gcp"`

              default: gcp

            - `project_number: string`

          - `Oidc object`

            Asserting party: a customer-registered OIDC federation issuer.

            - `type: optional "oidc"`

              default: oidc

            - `issuer: optional string or null`

              The federation issuer's URL. Null when the presented credential failed verification.

        - `ip_address: optional string or null`

        - `subject: optional string or null`

          The provider's verified identifier for the caller; its form depends on the provider.

        - `user_agent: optional string or null`

      - `AttestedDeviceActor object`

        An attested mobile device authenticated via Apple App Attest.

        - `type: optional "attested_device_actor"`

          default: attested_device_actor

        - `external_client_id: string`

        - `kid_hash: string`

        - `ip_address: optional string or null`

        - `user_agent: optional string or null`

    - `agent_id: string`

      The agent whose access was revoked, e.g. "cagt_01HX...".

    - `slack_channel_id: string`

      The Slack channel the agent's access was revoked from, e.g. "C01ABC...". Empty when the revoked grant covered the entire workspace.

    - `slack_team_id: string`

      The Slack workspace containing the channel, e.g. "T01ABC...".

    - `id: optional string`

      Unique identifier for the activity e.g. 'activity_abcd1234'

    - `created_at: optional string`

      When this activity occurred.

      format: date-time

    - `organization_id: optional string or null`

      Organization ID this activity is associated with

    - `organization_uuid: optional string or null`

      Organization UUID where the activity occurred. Null when the activity is not tied to an organization (for example, login and logout events or calls to the Compliance API).

  - `CcrAgentSlackBindingCreated object`

    A Claude Code agent was assigned to a Slack channel or workspace as its dedicated agent.

    - `type: optional "ccr_agent_slack_binding_created"`

      default: ccr_agent_slack_binding_created

    - `actor: APIActor or UserActor or UnauthenticatedUserActor or 9 more`

      - `APIActor object`

        - `type: optional "api_actor"`

          default: api_actor

        - `api_key_id: string`

        - `ip_address: string`

        - `user_agent: string`

      - `UserActor object`

        - `type: optional "user_actor"`

          default: user_actor

        - `email_address: string`

          format: email

        - `ip_address: string`

        - `user_agent: string`

        - `user_id: string`

      - `UnauthenticatedUserActor object`

        - `type: optional "unauthenticated_user_actor"`

          default: unauthenticated_user_actor

        - `ip_address: string`

        - `user_agent: string`

        - `unauthenticated_email_address: optional string or null`

          format: email

      - `AnthropicActor object`

        - `type: optional "anthropic_actor"`

          default: anthropic_actor

        - `email_address: optional string or null`

          format: email

      - `SystemActor object`

        Automated background processing performed by Anthropic systems, acting
        without a user or customer credential.

        - `type: optional "system_actor"`

          default: system_actor

        - `service: optional string or null`

          Name of the automated process that performed the action, when known.

      - `AgentActor object`

        An agent acting under its own identity rather than a user's.

        - `type: optional "agent_actor"`

          default: agent_actor

        - `agent_id: string`

          The agent's ID, such as "cagt_01HX...".

      - `AdminAPIKeyActor object`

        - `type: optional "admin_api_key_actor"`

          default: admin_api_key_actor

        - `admin_api_key_id: string`

        - `ip_address: string`

        - `user_agent: string`

      - `ServiceAccountActor object`

        - `type: optional "service_account_actor"`

          default: service_account_actor

        - `ip_address: string`

        - `service_account_id: string`

        - `user_agent: string`

      - `ScimDirectorySyncActor object`

        - `type: optional "scim_directory_sync_actor"`

          default: scim_directory_sync_actor

        - `directory_id: string`

        - `workos_event_id: string`

        - `idp_connection_type: optional string or null`

      - `FederatedIdentityActor object`

        A federated external workload authenticated via a verified OIDC token.

        Carries the verified issuer, subject, and audience claims from the
        presented JWT.

        - `type: optional "federated_identity_actor"`

          default: federated_identity_actor

        - `issuer: string`

        - `subject: string`

        - `audience: optional array of string`

        - `ip_address: optional string or null`

        - `user_agent: optional string or null`

      - `FederatedActor object`

        An external identity asserted by a trusted provider — a cloud-provider
        gateway or a customer-registered federation issuer — acting without an
        Anthropic-provisioned account or service account.

        - `type: optional "federated_actor"`

          default: federated_actor

        - `provider: Aws or Azure or Gcp or Oidc`

          - `Aws object`

            Asserting party: the AWS account the organization is bound to.

            - `type: optional "aws"`

              default: aws

            - `account_id: string`

            - `signed_principal: string`

              The AWS-signed ARN of the IAM principal that requested the token.

          - `Azure object`

            Asserting party: the Azure subscription the organization is bound to.

            - `type: optional "azure"`

              default: azure

            - `subscription_id: string`

          - `Gcp object`

            Asserting party: the GCP project the organization is bound to.

            - `type: optional "gcp"`

              default: gcp

            - `project_number: string`

          - `Oidc object`

            Asserting party: a customer-registered OIDC federation issuer.

            - `type: optional "oidc"`

              default: oidc

            - `issuer: optional string or null`

              The federation issuer's URL. Null when the presented credential failed verification.

        - `ip_address: optional string or null`

        - `subject: optional string or null`

          The provider's verified identifier for the caller; its form depends on the provider.

        - `user_agent: optional string or null`

      - `AttestedDeviceActor object`

        An attested mobile device authenticated via Apple App Attest.

        - `type: optional "attested_device_actor"`

          default: attested_device_actor

        - `external_client_id: string`

        - `kid_hash: string`

        - `ip_address: optional string or null`

        - `user_agent: optional string or null`

    - `agent_id: string`

      The agent the binding was created for, e.g. "cagt_01HX...".

    - `slack_channel_id: string`

      The Slack channel the agent was assigned to, e.g. "C01ABC...". Empty when the agent was assigned to the entire workspace.

    - `slack_team_id: string`

      The Slack workspace the agent was assigned to, e.g. "T01ABC...".

    - `id: optional string`

      Unique identifier for the activity e.g. 'activity_abcd1234'

    - `created_at: optional string`

      When this activity occurred.

      format: date-time

    - `organization_id: optional string or null`

      Organization ID this activity is associated with

    - `organization_uuid: optional string or null`

      Organization UUID where the activity occurred. Null when the activity is not tied to an organization (for example, login and logout events or calls to the Compliance API).

  - `CcrAgentSlackBindingDeleted object`

    A Claude Code agent's assignment to a Slack channel or workspace was removed.

    - `type: optional "ccr_agent_slack_binding_deleted"`

      default: ccr_agent_slack_binding_deleted

    - `actor: APIActor or UserActor or UnauthenticatedUserActor or 9 more`

      - `APIActor object`

        - `type: optional "api_actor"`

          default: api_actor

        - `api_key_id: string`

        - `ip_address: string`

        - `user_agent: string`

      - `UserActor object`

        - `type: optional "user_actor"`

          default: user_actor

        - `email_address: string`

          format: email

        - `ip_address: string`

        - `user_agent: string`

        - `user_id: string`

      - `UnauthenticatedUserActor object`

        - `type: optional "unauthenticated_user_actor"`

          default: unauthenticated_user_actor

        - `ip_address: string`

        - `user_agent: string`

        - `unauthenticated_email_address: optional string or null`

          format: email

      - `AnthropicActor object`

        - `type: optional "anthropic_actor"`

          default: anthropic_actor

        - `email_address: optional string or null`

          format: email

      - `SystemActor object`

        Automated background processing performed by Anthropic systems, acting
        without a user or customer credential.

        - `type: optional "system_actor"`

          default: system_actor

        - `service: optional string or null`

          Name of the automated process that performed the action, when known.

      - `AgentActor object`

        An agent acting under its own identity rather than a user's.

        - `type: optional "agent_actor"`

          default: agent_actor

        - `agent_id: string`

          The agent's ID, such as "cagt_01HX...".

      - `AdminAPIKeyActor object`

        - `type: optional "admin_api_key_actor"`

          default: admin_api_key_actor

        - `admin_api_key_id: string`

        - `ip_address: string`

        - `user_agent: string`

      - `ServiceAccountActor object`

        - `type: optional "service_account_actor"`

          default: service_account_actor

        - `ip_address: string`

        - `service_account_id: string`

        - `user_agent: string`

      - `ScimDirectorySyncActor object`

        - `type: optional "scim_directory_sync_actor"`

          default: scim_directory_sync_actor

        - `directory_id: string`

        - `workos_event_id: string`

        - `idp_connection_type: optional string or null`

      - `FederatedIdentityActor object`

        A federated external workload authenticated via a verified OIDC token.

        Carries the verified issuer, subject, and audience claims from the
        presented JWT.

        - `type: optional "federated_identity_actor"`

          default: federated_identity_actor

        - `issuer: string`

        - `subject: string`

        - `audience: optional array of string`

        - `ip_address: optional string or null`

        - `user_agent: optional string or null`

      - `FederatedActor object`

        An external identity asserted by a trusted provider — a cloud-provider
        gateway or a customer-registered federation issuer — acting without an
        Anthropic-provisioned account or service account.

        - `type: optional "federated_actor"`

          default: federated_actor

        - `provider: Aws or Azure or Gcp or Oidc`

          - `Aws object`

            Asserting party: the AWS account the organization is bound to.

            - `type: optional "aws"`

              default: aws

            - `account_id: string`

            - `signed_principal: string`

              The AWS-signed ARN of the IAM principal that requested the token.

          - `Azure object`

            Asserting party: the Azure subscription the organization is bound to.

            - `type: optional "azure"`

              default: azure

            - `subscription_id: string`

          - `Gcp object`

            Asserting party: the GCP project the organization is bound to.

            - `type: optional "gcp"`

              default: gcp

            - `project_number: string`

          - `Oidc object`

            Asserting party: a customer-registered OIDC federation issuer.

            - `type: optional "oidc"`

              default: oidc

            - `issuer: optional string or null`

              The federation issuer's URL. Null when the presented credential failed verification.

        - `ip_address: optional string or null`

        - `subject: optional string or null`

          The provider's verified identifier for the caller; its form depends on the provider.

        - `user_agent: optional string or null`

      - `AttestedDeviceActor object`

        An attested mobile device authenticated via Apple App Attest.

        - `type: optional "attested_device_actor"`

          default: attested_device_actor

        - `external_client_id: string`

        - `kid_hash: string`

        - `ip_address: optional string or null`

        - `user_agent: optional string or null`

    - `agent_id: string`

      The agent the binding was removed from, e.g. "cagt_01HX...".

    - `slack_channel_id: string`

      The Slack channel the agent was unassigned from, e.g. "C01ABC...". Empty when the assignment covered the entire workspace.

    - `slack_team_id: string`

      The Slack workspace the agent was unassigned from, e.g. "T01ABC...".

    - `id: optional string`

      Unique identifier for the activity e.g. 'activity_abcd1234'

    - `created_at: optional string`

      When this activity occurred.

      format: date-time

    - `organization_id: optional string or null`

      Organization ID this activity is associated with

    - `organization_uuid: optional string or null`

      Organization UUID where the activity occurred. Null when the activity is not tied to an organization (for example, login and logout events or calls to the Compliance API).

  - `CcrAgentUpdated object`

    A Claude Code agent's configuration was updated. Also emitted with updated_fields ["is_virtual"] alone when an auto-provisioned agent is promoted to a configured one, whether by an update request targeting it or by binding an agent proxy profile to it.

    - `type: optional "ccr_agent_updated"`

      default: ccr_agent_updated

    - `actor: APIActor or UserActor or UnauthenticatedUserActor or 9 more`

      - `APIActor object`

        - `type: optional "api_actor"`

          default: api_actor

        - `api_key_id: string`

        - `ip_address: string`

        - `user_agent: string`

      - `UserActor object`

        - `type: optional "user_actor"`

          default: user_actor

        - `email_address: string`

          format: email

        - `ip_address: string`

        - `user_agent: string`

        - `user_id: string`

      - `UnauthenticatedUserActor object`

        - `type: optional "unauthenticated_user_actor"`

          default: unauthenticated_user_actor

        - `ip_address: string`

        - `user_agent: string`

        - `unauthenticated_email_address: optional string or null`

          format: email

      - `AnthropicActor object`

        - `type: optional "anthropic_actor"`

          default: anthropic_actor

        - `email_address: optional string or null`

          format: email

      - `SystemActor object`

        Automated background processing performed by Anthropic systems, acting
        without a user or customer credential.

        - `type: optional "system_actor"`

          default: system_actor

        - `service: optional string or null`

          Name of the automated process that performed the action, when known.

      - `AgentActor object`

        An agent acting under its own identity rather than a user's.

        - `type: optional "agent_actor"`

          default: agent_actor

        - `agent_id: string`

          The agent's ID, such as "cagt_01HX...".

      - `AdminAPIKeyActor object`

        - `type: optional "admin_api_key_actor"`

          default: admin_api_key_actor

        - `admin_api_key_id: string`

        - `ip_address: string`

        - `user_agent: string`

      - `ServiceAccountActor object`

        - `type: optional "service_account_actor"`

          default: service_account_actor

        - `ip_address: string`

        - `service_account_id: string`

        - `user_agent: string`

      - `ScimDirectorySyncActor object`

        - `type: optional "scim_directory_sync_actor"`

          default: scim_directory_sync_actor

        - `directory_id: string`

        - `workos_event_id: string`

        - `idp_connection_type: optional string or null`

      - `FederatedIdentityActor object`

        A federated external workload authenticated via a verified OIDC token.

        Carries the verified issuer, subject, and audience claims from the
        presented JWT.

        - `type: optional "federated_identity_actor"`

          default: federated_identity_actor

        - `issuer: string`

        - `subject: string`

        - `audience: optional array of string`

        - `ip_address: optional string or null`

        - `user_agent: optional string or null`

      - `FederatedActor object`

        An external identity asserted by a trusted provider — a cloud-provider
        gateway or a customer-registered federation issuer — acting without an
        Anthropic-provisioned account or service account.

        - `type: optional "federated_actor"`

          default: federated_actor

        - `provider: Aws or Azure or Gcp or Oidc`

          - `Aws object`

            Asserting party: the AWS account the organization is bound to.

            - `type: optional "aws"`

              default: aws

            - `account_id: string`

            - `signed_principal: string`

              The AWS-signed ARN of the IAM principal that requested the token.

          - `Azure object`

            Asserting party: the Azure subscription the organization is bound to.

            - `type: optional "azure"`

              default: azure

            - `subscription_id: string`

          - `Gcp object`

            Asserting party: the GCP project the organization is bound to.

            - `type: optional "gcp"`

              default: gcp

            - `project_number: string`

          - `Oidc object`

            Asserting party: a customer-registered OIDC federation issuer.

            - `type: optional "oidc"`

              default: oidc

            - `issuer: optional string or null`

              The federation issuer's URL. Null when the presented credential failed verification.

        - `ip_address: optional string or null`

        - `subject: optional string or null`

          The provider's verified identifier for the caller; its form depends on the provider.

        - `user_agent: optional string or null`

      - `AttestedDeviceActor object`

        An attested mobile device authenticated via Apple App Attest.

        - `type: optional "attested_device_actor"`

          default: attested_device_actor

        - `external_client_id: string`

        - `kid_hash: string`

        - `ip_address: optional string or null`

        - `user_agent: optional string or null`

    - `agent_id: string`

      The agent that was updated, e.g. "cagt_01HX...".

    - `default_source_urls_truncated: boolean`

      Whether default_source_urls was capped and omits some of the granted repositories.

    - `omitted_source_url_count: number`

      Number of default repository entries that could not be safely rendered as a credential-free URL and were omitted from default_source_urls. A non-zero value with an empty list means repositories were granted but could not be displayed — not that all repositories were removed.

    - `id: optional string`

      Unique identifier for the activity e.g. 'activity_abcd1234'

    - `created_at: optional string`

      When this activity occurred.

      format: date-time

    - `default_source_urls: optional array of string`

      The agent's default repository URLs after the update, reduced to scheme, host, and path — credentials and query parameters are never included. Populated only when the update changed them — "default_source_urls" appears in updated_fields. Empty while listed in updated_fields AND omitted_source_url_count is 0 means all default repositories were removed. At most 100 entries are included; default_source_urls_truncated indicates when more were granted.

    - `delegation_result_policy: optional string or null`

      The agent's review policy for Claude Tag tasks that use a member's personal connectors, after the update: "choice" (each member chooses), "review" (members review every result), "direct" (reviewing every result is not offered), or "default" when the update removed the agent's own value. Owners set it for the whole organization, on the organization-level agent. Takes effect only on the Enterprise plan. Present only when the update included it.

    - `guest_policy: optional string or null`

      The agent's response policy for Slack channels that include guest users and Slack Connect channels shared with other organizations, after the update: "allow", "restrict", "channel" (the agent responds, using only that channel's own content and configuration), or "default" when the update removed the agent-specific policy so the agent inherits the surrounding default. In Slack Connect channels "allow" gives at most "channel" access. Present only when the update changed it.

    - `organization_id: optional string or null`

      Organization ID this activity is associated with

    - `organization_uuid: optional string or null`

      Organization UUID where the activity occurred. Null when the activity is not tied to an organization (for example, login and logout events or calls to the Compliance API).

    - `slack_alias: optional string or null`

      The agent's Slack trigger word after the update. Present only when the update changed it. An empty value means the agent responds to bare "@Claude" mentions.

    - `updated_fields: optional array of string`

      Names of the configuration fields included in the update, e.g. "display_name", "system_prompt_addendum", "guest_policy". Includes "is_virtual" when this update was the first administrator action on an auto-provisioned agent — a durable state change even when no other field was supplied.

  - `CcrChannelManagerAdded object`

    An org owner/admin assigned an organization member to manage the Claude-in-Slack configuration of one Slack channel.

    - `type: optional "ccr_channel_manager_added"`

      default: ccr_channel_manager_added

    - `actor: APIActor or UserActor or UnauthenticatedUserActor or 9 more`

      - `APIActor object`

        - `type: optional "api_actor"`

          default: api_actor

        - `api_key_id: string`

        - `ip_address: string`

        - `user_agent: string`

      - `UserActor object`

        - `type: optional "user_actor"`

          default: user_actor

        - `email_address: string`

          format: email

        - `ip_address: string`

        - `user_agent: string`

        - `user_id: string`

      - `UnauthenticatedUserActor object`

        - `type: optional "unauthenticated_user_actor"`

          default: unauthenticated_user_actor

        - `ip_address: string`

        - `user_agent: string`

        - `unauthenticated_email_address: optional string or null`

          format: email

      - `AnthropicActor object`

        - `type: optional "anthropic_actor"`

          default: anthropic_actor

        - `email_address: optional string or null`

          format: email

      - `SystemActor object`

        Automated background processing performed by Anthropic systems, acting
        without a user or customer credential.

        - `type: optional "system_actor"`

          default: system_actor

        - `service: optional string or null`

          Name of the automated process that performed the action, when known.

      - `AgentActor object`

        An agent acting under its own identity rather than a user's.

        - `type: optional "agent_actor"`

          default: agent_actor

        - `agent_id: string`

          The agent's ID, such as "cagt_01HX...".

      - `AdminAPIKeyActor object`

        - `type: optional "admin_api_key_actor"`

          default: admin_api_key_actor

        - `admin_api_key_id: string`

        - `ip_address: string`

        - `user_agent: string`

      - `ServiceAccountActor object`

        - `type: optional "service_account_actor"`

          default: service_account_actor

        - `ip_address: string`

        - `service_account_id: string`

        - `user_agent: string`

      - `ScimDirectorySyncActor object`

        - `type: optional "scim_directory_sync_actor"`

          default: scim_directory_sync_actor

        - `directory_id: string`

        - `workos_event_id: string`

        - `idp_connection_type: optional string or null`

      - `FederatedIdentityActor object`

        A federated external workload authenticated via a verified OIDC token.

        Carries the verified issuer, subject, and audience claims from the
        presented JWT.

        - `type: optional "federated_identity_actor"`

          default: federated_identity_actor

        - `issuer: string`

        - `subject: string`

        - `audience: optional array of string`

        - `ip_address: optional string or null`

        - `user_agent: optional string or null`

      - `FederatedActor object`

        An external identity asserted by a trusted provider — a cloud-provider
        gateway or a customer-registered federation issuer — acting without an
        Anthropic-provisioned account or service account.

        - `type: optional "federated_actor"`

          default: federated_actor

        - `provider: Aws or Azure or Gcp or Oidc`

          - `Aws object`

            Asserting party: the AWS account the organization is bound to.

            - `type: optional "aws"`

              default: aws

            - `account_id: string`

            - `signed_principal: string`

              The AWS-signed ARN of the IAM principal that requested the token.

          - `Azure object`

            Asserting party: the Azure subscription the organization is bound to.

            - `type: optional "azure"`

              default: azure

            - `subscription_id: string`

          - `Gcp object`

            Asserting party: the GCP project the organization is bound to.

            - `type: optional "gcp"`

              default: gcp

            - `project_number: string`

          - `Oidc object`

            Asserting party: a customer-registered OIDC federation issuer.

            - `type: optional "oidc"`

              default: oidc

            - `issuer: optional string or null`

              The federation issuer's URL. Null when the presented credential failed verification.

        - `ip_address: optional string or null`

        - `subject: optional string or null`

          The provider's verified identifier for the caller; its form depends on the provider.

        - `user_agent: optional string or null`

      - `AttestedDeviceActor object`

        An attested mobile device authenticated via Apple App Attest.

        - `type: optional "attested_device_actor"`

          default: attested_device_actor

        - `external_client_id: string`

        - `kid_hash: string`

        - `ip_address: optional string or null`

        - `user_agent: optional string or null`

    - `agent_id: string`

      The channel's Claude agent (cagt_...) the assignment is recorded against.

    - `slack_channel_id: string`

      The Slack channel the member may now manage, e.g. "C01ABC...".

    - `slack_team_id: string`

      The Slack workspace containing the channel, e.g. "T01ABC...".

    - `user_id: string`

      Tagged ID of the member who was assigned.

    - `id: optional string`

      Unique identifier for the activity e.g. 'activity_abcd1234'

    - `created_at: optional string`

      When this activity occurred.

      format: date-time

    - `organization_id: optional string or null`

      Organization ID this activity is associated with

    - `organization_uuid: optional string or null`

      Organization UUID where the activity occurred. Null when the activity is not tied to an organization (for example, login and logout events or calls to the Compliance API).

  - `CcrChannelManagerRemoved object`

    An org owner/admin removed an organization member's assignment to manage the Claude-in-Slack configuration of one Slack channel.

    - `type: optional "ccr_channel_manager_removed"`

      default: ccr_channel_manager_removed

    - `actor: APIActor or UserActor or UnauthenticatedUserActor or 9 more`

      - `APIActor object`

        - `type: optional "api_actor"`

          default: api_actor

        - `api_key_id: string`

        - `ip_address: string`

        - `user_agent: string`

      - `UserActor object`

        - `type: optional "user_actor"`

          default: user_actor

        - `email_address: string`

          format: email

        - `ip_address: string`

        - `user_agent: string`

        - `user_id: string`

      - `UnauthenticatedUserActor object`

        - `type: optional "unauthenticated_user_actor"`

          default: unauthenticated_user_actor

        - `ip_address: string`

        - `user_agent: string`

        - `unauthenticated_email_address: optional string or null`

          format: email

      - `AnthropicActor object`

        - `type: optional "anthropic_actor"`

          default: anthropic_actor

        - `email_address: optional string or null`

          format: email

      - `SystemActor object`

        Automated background processing performed by Anthropic systems, acting
        without a user or customer credential.

        - `type: optional "system_actor"`

          default: system_actor

        - `service: optional string or null`

          Name of the automated process that performed the action, when known.

      - `AgentActor object`

        An agent acting under its own identity rather than a user's.

        - `type: optional "agent_actor"`

          default: agent_actor

        - `agent_id: string`

          The agent's ID, such as "cagt_01HX...".

      - `AdminAPIKeyActor object`

        - `type: optional "admin_api_key_actor"`

          default: admin_api_key_actor

        - `admin_api_key_id: string`

        - `ip_address: string`

        - `user_agent: string`

      - `ServiceAccountActor object`

        - `type: optional "service_account_actor"`

          default: service_account_actor

        - `ip_address: string`

        - `service_account_id: string`

        - `user_agent: string`

      - `ScimDirectorySyncActor object`

        - `type: optional "scim_directory_sync_actor"`

          default: scim_directory_sync_actor

        - `directory_id: string`

        - `workos_event_id: string`

        - `idp_connection_type: optional string or null`

      - `FederatedIdentityActor object`

        A federated external workload authenticated via a verified OIDC token.

        Carries the verified issuer, subject, and audience claims from the
        presented JWT.

        - `type: optional "federated_identity_actor"`

          default: federated_identity_actor

        - `issuer: string`

        - `subject: string`

        - `audience: optional array of string`

        - `ip_address: optional string or null`

        - `user_agent: optional string or null`

      - `FederatedActor object`

        An external identity asserted by a trusted provider — a cloud-provider
        gateway or a customer-registered federation issuer — acting without an
        Anthropic-provisioned account or service account.

        - `type: optional "federated_actor"`

          default: federated_actor

        - `provider: Aws or Azure or Gcp or Oidc`

          - `Aws object`

            Asserting party: the AWS account the organization is bound to.

            - `type: optional "aws"`

              default: aws

            - `account_id: string`

            - `signed_principal: string`

              The AWS-signed ARN of the IAM principal that requested the token.

          - `Azure object`

            Asserting party: the Azure subscription the organization is bound to.

            - `type: optional "azure"`

              default: azure

            - `subscription_id: string`

          - `Gcp object`

            Asserting party: the GCP project the organization is bound to.

            - `type: optional "gcp"`

              default: gcp

            - `project_number: string`

          - `Oidc object`

            Asserting party: a customer-registered OIDC federation issuer.

            - `type: optional "oidc"`

              default: oidc

            - `issuer: optional string or null`

              The federation issuer's URL. Null when the presented credential failed verification.

        - `ip_address: optional string or null`

        - `subject: optional string or null`

          The provider's verified identifier for the caller; its form depends on the provider.

        - `user_agent: optional string or null`

      - `AttestedDeviceActor object`

        An attested mobile device authenticated via Apple App Attest.

        - `type: optional "attested_device_actor"`

          default: attested_device_actor

        - `external_client_id: string`

        - `kid_hash: string`

        - `ip_address: optional string or null`

        - `user_agent: optional string or null`

    - `agent_id: string`

      The channel's Claude agent (cagt_...) the assignment was recorded against.

    - `slack_channel_id: string`

      The Slack channel the member managed, e.g. "C01ABC...".

    - `slack_team_id: string`

      The Slack workspace containing the channel, e.g. "T01ABC...".

    - `user_id: string`

      Tagged ID of the member whose assignment was removed.

    - `id: optional string`

      Unique identifier for the activity e.g. 'activity_abcd1234'

    - `created_at: optional string`

      When this activity occurred.

      format: date-time

    - `organization_id: optional string or null`

      Organization ID this activity is associated with

    - `organization_uuid: optional string or null`

      Organization UUID where the activity occurred. Null when the activity is not tied to an organization (for example, login and logout events or calls to the Compliance API).

  - `CcrCrossSessionMessageAccepted object`

    A message from one of a user's Claude Code cloud sessions was accepted into another of the same user's sessions that requires a trusted device. A cloud session has no device, so the server checked that the sending session requires a trusted device too. The message text is not recorded.

    - `type: optional "ccr_cross_session_message_accepted"`

      default: ccr_cross_session_message_accepted

    - `actor: APIActor or UserActor or UnauthenticatedUserActor or 9 more`

      - `APIActor object`

        - `type: optional "api_actor"`

          default: api_actor

        - `api_key_id: string`

        - `ip_address: string`

        - `user_agent: string`

      - `UserActor object`

        - `type: optional "user_actor"`

          default: user_actor

        - `email_address: string`

          format: email

        - `ip_address: string`

        - `user_agent: string`

        - `user_id: string`

      - `UnauthenticatedUserActor object`

        - `type: optional "unauthenticated_user_actor"`

          default: unauthenticated_user_actor

        - `ip_address: string`

        - `user_agent: string`

        - `unauthenticated_email_address: optional string or null`

          format: email

      - `AnthropicActor object`

        - `type: optional "anthropic_actor"`

          default: anthropic_actor

        - `email_address: optional string or null`

          format: email

      - `SystemActor object`

        Automated background processing performed by Anthropic systems, acting
        without a user or customer credential.

        - `type: optional "system_actor"`

          default: system_actor

        - `service: optional string or null`

          Name of the automated process that performed the action, when known.

      - `AgentActor object`

        An agent acting under its own identity rather than a user's.

        - `type: optional "agent_actor"`

          default: agent_actor

        - `agent_id: string`

          The agent's ID, such as "cagt_01HX...".

      - `AdminAPIKeyActor object`

        - `type: optional "admin_api_key_actor"`

          default: admin_api_key_actor

        - `admin_api_key_id: string`

        - `ip_address: string`

        - `user_agent: string`

      - `ServiceAccountActor object`

        - `type: optional "service_account_actor"`

          default: service_account_actor

        - `ip_address: string`

        - `service_account_id: string`

        - `user_agent: string`

      - `ScimDirectorySyncActor object`

        - `type: optional "scim_directory_sync_actor"`

          default: scim_directory_sync_actor

        - `directory_id: string`

        - `workos_event_id: string`

        - `idp_connection_type: optional string or null`

      - `FederatedIdentityActor object`

        A federated external workload authenticated via a verified OIDC token.

        Carries the verified issuer, subject, and audience claims from the
        presented JWT.

        - `type: optional "federated_identity_actor"`

          default: federated_identity_actor

        - `issuer: string`

        - `subject: string`

        - `audience: optional array of string`

        - `ip_address: optional string or null`

        - `user_agent: optional string or null`

      - `FederatedActor object`

        An external identity asserted by a trusted provider — a cloud-provider
        gateway or a customer-registered federation issuer — acting without an
        Anthropic-provisioned account or service account.

        - `type: optional "federated_actor"`

          default: federated_actor

        - `provider: Aws or Azure or Gcp or Oidc`

          - `Aws object`

            Asserting party: the AWS account the organization is bound to.

            - `type: optional "aws"`

              default: aws

            - `account_id: string`

            - `signed_principal: string`

              The AWS-signed ARN of the IAM principal that requested the token.

          - `Azure object`

            Asserting party: the Azure subscription the organization is bound to.

            - `type: optional "azure"`

              default: azure

            - `subscription_id: string`

          - `Gcp object`

            Asserting party: the GCP project the organization is bound to.

            - `type: optional "gcp"`

              default: gcp

            - `project_number: string`

          - `Oidc object`

            Asserting party: a customer-registered OIDC federation issuer.

            - `type: optional "oidc"`

              default: oidc

            - `issuer: optional string or null`

              The federation issuer's URL. Null when the presented credential failed verification.

        - `ip_address: optional string or null`

        - `subject: optional string or null`

          The provider's verified identifier for the caller; its form depends on the provider.

        - `user_agent: optional string or null`

      - `AttestedDeviceActor object`

        An attested mobile device authenticated via Apple App Attest.

        - `type: optional "attested_device_actor"`

          default: attested_device_actor

        - `external_client_id: string`

        - `kid_hash: string`

        - `ip_address: optional string or null`

        - `user_agent: optional string or null`

    - `message_id: string`

      The message as it appears in the receiving session's transcript, e.g. "csev_01HX...".

    - `sender_session_id: string`

      The session that sent the message, e.g. "cse_01HX...".

    - `target_session_id: string`

      The session that received the message, e.g. "cse_01HX...".

    - `id: optional string`

      Unique identifier for the activity e.g. 'activity_abcd1234'

    - `created_at: optional string`

      When this activity occurred.

      format: date-time

    - `organization_id: optional string or null`

      Organization ID this activity is associated with

    - `organization_uuid: optional string or null`

      Organization UUID where the activity occurred. Null when the activity is not tied to an organization (for example, login and logout events or calls to the Compliance API).

  - `CcrRoleChannelAssignmentDeleted object`

    CcrRoleChannelAssignmentDeleted is emitted when an org owner/admin removes an RBAC role's channel assignment row (the role reverts to granting zero channels).

    - `type: optional "ccr_role_channel_assignment_deleted"`

      default: ccr_role_channel_assignment_deleted

    - `actor: APIActor or UserActor or UnauthenticatedUserActor or 9 more`

      - `APIActor object`

        - `type: optional "api_actor"`

          default: api_actor

        - `api_key_id: string`

        - `ip_address: string`

        - `user_agent: string`

      - `UserActor object`

        - `type: optional "user_actor"`

          default: user_actor

        - `email_address: string`

          format: email

        - `ip_address: string`

        - `user_agent: string`

        - `user_id: string`

      - `UnauthenticatedUserActor object`

        - `type: optional "unauthenticated_user_actor"`

          default: unauthenticated_user_actor

        - `ip_address: string`

        - `user_agent: string`

        - `unauthenticated_email_address: optional string or null`

          format: email

      - `AnthropicActor object`

        - `type: optional "anthropic_actor"`

          default: anthropic_actor

        - `email_address: optional string or null`

          format: email

      - `SystemActor object`

        Automated background processing performed by Anthropic systems, acting
        without a user or customer credential.

        - `type: optional "system_actor"`

          default: system_actor

        - `service: optional string or null`

          Name of the automated process that performed the action, when known.

      - `AgentActor object`

        An agent acting under its own identity rather than a user's.

        - `type: optional "agent_actor"`

          default: agent_actor

        - `agent_id: string`

          The agent's ID, such as "cagt_01HX...".

      - `AdminAPIKeyActor object`

        - `type: optional "admin_api_key_actor"`

          default: admin_api_key_actor

        - `admin_api_key_id: string`

        - `ip_address: string`

        - `user_agent: string`

      - `ServiceAccountActor object`

        - `type: optional "service_account_actor"`

          default: service_account_actor

        - `ip_address: string`

        - `service_account_id: string`

        - `user_agent: string`

      - `ScimDirectorySyncActor object`

        - `type: optional "scim_directory_sync_actor"`

          default: scim_directory_sync_actor

        - `directory_id: string`

        - `workos_event_id: string`

        - `idp_connection_type: optional string or null`

      - `FederatedIdentityActor object`

        A federated external workload authenticated via a verified OIDC token.

        Carries the verified issuer, subject, and audience claims from the
        presented JWT.

        - `type: optional "federated_identity_actor"`

          default: federated_identity_actor

        - `issuer: string`

        - `subject: string`

        - `audience: optional array of string`

        - `ip_address: optional string or null`

        - `user_agent: optional string or null`

      - `FederatedActor object`

        An external identity asserted by a trusted provider — a cloud-provider
        gateway or a customer-registered federation issuer — acting without an
        Anthropic-provisioned account or service account.

        - `type: optional "federated_actor"`

          default: federated_actor

        - `provider: Aws or Azure or Gcp or Oidc`

          - `Aws object`

            Asserting party: the AWS account the organization is bound to.

            - `type: optional "aws"`

              default: aws

            - `account_id: string`

            - `signed_principal: string`

              The AWS-signed ARN of the IAM principal that requested the token.

          - `Azure object`

            Asserting party: the Azure subscription the organization is bound to.

            - `type: optional "azure"`

              default: azure

            - `subscription_id: string`

          - `Gcp object`

            Asserting party: the GCP project the organization is bound to.

            - `type: optional "gcp"`

              default: gcp

            - `project_number: string`

          - `Oidc object`

            Asserting party: a customer-registered OIDC federation issuer.

            - `type: optional "oidc"`

              default: oidc

            - `issuer: optional string or null`

              The federation issuer's URL. Null when the presented credential failed verification.

        - `ip_address: optional string or null`

        - `subject: optional string or null`

          The provider's verified identifier for the caller; its form depends on the provider.

        - `user_agent: optional string or null`

      - `AttestedDeviceActor object`

        An attested mobile device authenticated via Apple App Attest.

        - `type: optional "attested_device_actor"`

          default: attested_device_actor

        - `external_client_id: string`

        - `kid_hash: string`

        - `ip_address: optional string or null`

        - `user_agent: optional string or null`

    - `previous_channel_count: number`

      Number of (team, channel) pairs the role was assigned before deletion.

    - `role_id: string`

      Tagged ID of the role whose channel assignment was removed.

    - `id: optional string`

      Unique identifier for the activity e.g. 'activity_abcd1234'

    - `created_at: optional string`

      When this activity occurred.

      format: date-time

    - `organization_id: optional string or null`

      Organization ID this activity is associated with

    - `organization_uuid: optional string or null`

      Organization UUID where the activity occurred. Null when the activity is not tied to an organization (for example, login and logout events or calls to the Compliance API).

  - `CcrRoleChannelAssignmentUpdated object`

    CcrRoleChannelAssignmentUpdated is emitted when an org owner/admin sets or replaces the list of Slack channels an RBAC role's holders may configure via the delegated Claude-in-Slack channel-manage surface.

    - `type: optional "ccr_role_channel_assignment_updated"`

      default: ccr_role_channel_assignment_updated

    - `actor: APIActor or UserActor or UnauthenticatedUserActor or 9 more`

      - `APIActor object`

        - `type: optional "api_actor"`

          default: api_actor

        - `api_key_id: string`

        - `ip_address: string`

        - `user_agent: string`

      - `UserActor object`

        - `type: optional "user_actor"`

          default: user_actor

        - `email_address: string`

          format: email

        - `ip_address: string`

        - `user_agent: string`

        - `user_id: string`

      - `UnauthenticatedUserActor object`

        - `type: optional "unauthenticated_user_actor"`

          default: unauthenticated_user_actor

        - `ip_address: string`

        - `user_agent: string`

        - `unauthenticated_email_address: optional string or null`

          format: email

      - `AnthropicActor object`

        - `type: optional "anthropic_actor"`

          default: anthropic_actor

        - `email_address: optional string or null`

          format: email

      - `SystemActor object`

        Automated background processing performed by Anthropic systems, acting
        without a user or customer credential.

        - `type: optional "system_actor"`

          default: system_actor

        - `service: optional string or null`

          Name of the automated process that performed the action, when known.

      - `AgentActor object`

        An agent acting under its own identity rather than a user's.

        - `type: optional "agent_actor"`

          default: agent_actor

        - `agent_id: string`

          The agent's ID, such as "cagt_01HX...".

      - `AdminAPIKeyActor object`

        - `type: optional "admin_api_key_actor"`

          default: admin_api_key_actor

        - `admin_api_key_id: string`

        - `ip_address: string`

        - `user_agent: string`

      - `ServiceAccountActor object`

        - `type: optional "service_account_actor"`

          default: service_account_actor

        - `ip_address: string`

        - `service_account_id: string`

        - `user_agent: string`

      - `ScimDirectorySyncActor object`

        - `type: optional "scim_directory_sync_actor"`

          default: scim_directory_sync_actor

        - `directory_id: string`

        - `workos_event_id: string`

        - `idp_connection_type: optional string or null`

      - `FederatedIdentityActor object`

        A federated external workload authenticated via a verified OIDC token.

        Carries the verified issuer, subject, and audience claims from the
        presented JWT.

        - `type: optional "federated_identity_actor"`

          default: federated_identity_actor

        - `issuer: string`

        - `subject: string`

        - `audience: optional array of string`

        - `ip_address: optional string or null`

        - `user_agent: optional string or null`

      - `FederatedActor object`

        An external identity asserted by a trusted provider — a cloud-provider
        gateway or a customer-registered federation issuer — acting without an
        Anthropic-provisioned account or service account.

        - `type: optional "federated_actor"`

          default: federated_actor

        - `provider: Aws or Azure or Gcp or Oidc`

          - `Aws object`

            Asserting party: the AWS account the organization is bound to.

            - `type: optional "aws"`

              default: aws

            - `account_id: string`

            - `signed_principal: string`

              The AWS-signed ARN of the IAM principal that requested the token.

          - `Azure object`

            Asserting party: the Azure subscription the organization is bound to.

            - `type: optional "azure"`

              default: azure

            - `subscription_id: string`

          - `Gcp object`

            Asserting party: the GCP project the organization is bound to.

            - `type: optional "gcp"`

              default: gcp

            - `project_number: string`

          - `Oidc object`

            Asserting party: a customer-registered OIDC federation issuer.

            - `type: optional "oidc"`

              default: oidc

            - `issuer: optional string or null`

              The federation issuer's URL. Null when the presented credential failed verification.

        - `ip_address: optional string or null`

        - `subject: optional string or null`

          The provider's verified identifier for the caller; its form depends on the provider.

        - `user_agent: optional string or null`

      - `AttestedDeviceActor object`

        An attested mobile device authenticated via Apple App Attest.

        - `type: optional "attested_device_actor"`

          default: attested_device_actor

        - `external_client_id: string`

        - `kid_hash: string`

        - `ip_address: optional string or null`

        - `user_agent: optional string or null`

    - `channel_count: number`

      Number of channels assigned after the write.

    - `previous_channel_count: number`

      Number of channels assigned before the write.

    - `role_id: string`

      Tagged ID of the role whose channel assignment was written.

    - `id: optional string`

      Unique identifier for the activity e.g. 'activity_abcd1234'

    - `agent_ids: optional array of string`

      The channel-silo agents (cagt_...) assigned after the write. Capped at 100 entries; channel_count carries the uncapped total.

    - `created_at: optional string`

      When this activity occurred.

      format: date-time

    - `organization_id: optional string or null`

      Organization ID this activity is associated with

    - `organization_uuid: optional string or null`

      Organization UUID where the activity occurred. Null when the activity is not tied to an organization (for example, login and logout events or calls to the Compliance API).

  - `CcrRoutineTagsUpdated object`

    The tags on a Claude Code routine (also called a scheduled task in the apps) were changed: a value was set or changed for some tag keys, or removed for others.

    - `type: optional "ccr_routine_tags_updated"`

      default: ccr_routine_tags_updated

    - `actor: APIActor or UserActor or UnauthenticatedUserActor or 9 more`

      - `APIActor object`

        - `type: optional "api_actor"`

          default: api_actor

        - `api_key_id: string`

        - `ip_address: string`

        - `user_agent: string`

      - `UserActor object`

        - `type: optional "user_actor"`

          default: user_actor

        - `email_address: string`

          format: email

        - `ip_address: string`

        - `user_agent: string`

        - `user_id: string`

      - `UnauthenticatedUserActor object`

        - `type: optional "unauthenticated_user_actor"`

          default: unauthenticated_user_actor

        - `ip_address: string`

        - `user_agent: string`

        - `unauthenticated_email_address: optional string or null`

          format: email

      - `AnthropicActor object`

        - `type: optional "anthropic_actor"`

          default: anthropic_actor

        - `email_address: optional string or null`

          format: email

      - `SystemActor object`

        Automated background processing performed by Anthropic systems, acting
        without a user or customer credential.

        - `type: optional "system_actor"`

          default: system_actor

        - `service: optional string or null`

          Name of the automated process that performed the action, when known.

      - `AgentActor object`

        An agent acting under its own identity rather than a user's.

        - `type: optional "agent_actor"`

          default: agent_actor

        - `agent_id: string`

          The agent's ID, such as "cagt_01HX...".

      - `AdminAPIKeyActor object`

        - `type: optional "admin_api_key_actor"`

          default: admin_api_key_actor

        - `admin_api_key_id: string`

        - `ip_address: string`

        - `user_agent: string`

      - `ServiceAccountActor object`

        - `type: optional "service_account_actor"`

          default: service_account_actor

        - `ip_address: string`

        - `service_account_id: string`

        - `user_agent: string`

      - `ScimDirectorySyncActor object`

        - `type: optional "scim_directory_sync_actor"`

          default: scim_directory_sync_actor

        - `directory_id: string`

        - `workos_event_id: string`

        - `idp_connection_type: optional string or null`

      - `FederatedIdentityActor object`

        A federated external workload authenticated via a verified OIDC token.

        Carries the verified issuer, subject, and audience claims from the
        presented JWT.

        - `type: optional "federated_identity_actor"`

          default: federated_identity_actor

        - `issuer: string`

        - `subject: string`

        - `audience: optional array of string`

        - `ip_address: optional string or null`

        - `user_agent: optional string or null`

      - `FederatedActor object`

        An external identity asserted by a trusted provider — a cloud-provider
        gateway or a customer-registered federation issuer — acting without an
        Anthropic-provisioned account or service account.

        - `type: optional "federated_actor"`

          default: federated_actor

        - `provider: Aws or Azure or Gcp or Oidc`

          - `Aws object`

            Asserting party: the AWS account the organization is bound to.

            - `type: optional "aws"`

              default: aws

            - `account_id: string`

            - `signed_principal: string`

              The AWS-signed ARN of the IAM principal that requested the token.

          - `Azure object`

            Asserting party: the Azure subscription the organization is bound to.

            - `type: optional "azure"`

              default: azure

            - `subscription_id: string`

          - `Gcp object`

            Asserting party: the GCP project the organization is bound to.

            - `type: optional "gcp"`

              default: gcp

            - `project_number: string`

          - `Oidc object`

            Asserting party: a customer-registered OIDC federation issuer.

            - `type: optional "oidc"`

              default: oidc

            - `issuer: optional string or null`

              The federation issuer's URL. Null when the presented credential failed verification.

        - `ip_address: optional string or null`

        - `subject: optional string or null`

          The provider's verified identifier for the caller; its form depends on the provider.

        - `user_agent: optional string or null`

      - `AttestedDeviceActor object`

        An attested mobile device authenticated via Apple App Attest.

        - `type: optional "attested_device_actor"`

          default: attested_device_actor

        - `external_client_id: string`

        - `kid_hash: string`

        - `ip_address: optional string or null`

        - `user_agent: optional string or null`

    - `scheduled_task_id: string`

      The routine, e.g. "trig_01HX...".

    - `id: optional string`

      Unique identifier for the activity e.g. 'activity_abcd1234'

    - `created_at: optional string`

      When this activity occurred.

      format: date-time

    - `organization_id: optional string or null`

      Organization ID this activity is associated with

    - `organization_uuid: optional string or null`

      Organization UUID where the activity occurred. Null when the activity is not tied to an organization (for example, login and logout events or calls to the Compliance API).

    - `removed_claude_project_tag_key_ids: optional array of string`

      Tagged IDs of the tag keys whose value was removed from the routine.

    - `set_claude_project_tag_key_ids: optional array of string`

      Tagged IDs of the tag keys whose value on the routine was set or changed.

  - `CcrSessionCreated object`

    A Claude Code session was created. A session is one coding interaction with Claude.

    - `type: optional "ccr_session_created"`

      default: ccr_session_created

    - `actor: APIActor or UserActor or UnauthenticatedUserActor or 9 more`

      - `APIActor object`

        - `type: optional "api_actor"`

          default: api_actor

        - `api_key_id: string`

        - `ip_address: string`

        - `user_agent: string`

      - `UserActor object`

        - `type: optional "user_actor"`

          default: user_actor

        - `email_address: string`

          format: email

        - `ip_address: string`

        - `user_agent: string`

        - `user_id: string`

      - `UnauthenticatedUserActor object`

        - `type: optional "unauthenticated_user_actor"`

          default: unauthenticated_user_actor

        - `ip_address: string`

        - `user_agent: string`

        - `unauthenticated_email_address: optional string or null`

          format: email

      - `AnthropicActor object`

        - `type: optional "anthropic_actor"`

          default: anthropic_actor

        - `email_address: optional string or null`

          format: email

      - `SystemActor object`

        Automated background processing performed by Anthropic systems, acting
        without a user or customer credential.

        - `type: optional "system_actor"`

          default: system_actor

        - `service: optional string or null`

          Name of the automated process that performed the action, when known.

      - `AgentActor object`

        An agent acting under its own identity rather than a user's.

        - `type: optional "agent_actor"`

          default: agent_actor

        - `agent_id: string`

          The agent's ID, such as "cagt_01HX...".

      - `AdminAPIKeyActor object`

        - `type: optional "admin_api_key_actor"`

          default: admin_api_key_actor

        - `admin_api_key_id: string`

        - `ip_address: string`

        - `user_agent: string`

      - `ServiceAccountActor object`

        - `type: optional "service_account_actor"`

          default: service_account_actor

        - `ip_address: string`

        - `service_account_id: string`

        - `user_agent: string`

      - `ScimDirectorySyncActor object`

        - `type: optional "scim_directory_sync_actor"`

          default: scim_directory_sync_actor

        - `directory_id: string`

        - `workos_event_id: string`

        - `idp_connection_type: optional string or null`

      - `FederatedIdentityActor object`

        A federated external workload authenticated via a verified OIDC token.

        Carries the verified issuer, subject, and audience claims from the
        presented JWT.

        - `type: optional "federated_identity_actor"`

          default: federated_identity_actor

        - `issuer: string`

        - `subject: string`

        - `audience: optional array of string`

        - `ip_address: optional string or null`

        - `user_agent: optional string or null`

      - `FederatedActor object`

        An external identity asserted by a trusted provider — a cloud-provider
        gateway or a customer-registered federation issuer — acting without an
        Anthropic-provisioned account or service account.

        - `type: optional "federated_actor"`

          default: federated_actor

        - `provider: Aws or Azure or Gcp or Oidc`

          - `Aws object`

            Asserting party: the AWS account the organization is bound to.

            - `type: optional "aws"`

              default: aws

            - `account_id: string`

            - `signed_principal: string`

              The AWS-signed ARN of the IAM principal that requested the token.

          - `Azure object`

            Asserting party: the Azure subscription the organization is bound to.

            - `type: optional "azure"`

              default: azure

            - `subscription_id: string`

          - `Gcp object`

            Asserting party: the GCP project the organization is bound to.

            - `type: optional "gcp"`

              default: gcp

            - `project_number: string`

          - `Oidc object`

            Asserting party: a customer-registered OIDC federation issuer.

            - `type: optional "oidc"`

              default: oidc

            - `issuer: optional string or null`

              The federation issuer's URL. Null when the presented credential failed verification.

        - `ip_address: optional string or null`

        - `subject: optional string or null`

          The provider's verified identifier for the caller; its form depends on the provider.

        - `user_agent: optional string or null`

      - `AttestedDeviceActor object`

        An attested mobile device authenticated via Apple App Attest.

        - `type: optional "attested_device_actor"`

          default: attested_device_actor

        - `external_client_id: string`

        - `kid_hash: string`

        - `ip_address: optional string or null`

        - `user_agent: optional string or null`

    - `session_id: string`

      The session that was created, e.g. "cse_01HX...".

    - `id: optional string`

      Unique identifier for the activity e.g. 'activity_abcd1234'

    - `agent_id: optional string or null`

      The Claude Code agent attached to the session, e.g. "cagt_01HX...". Omitted when the session was created without an agent.

    - `claude_project_id: optional string or null`

      The Claude project named when the session was created, e.g. "claude_proj_01HX...". Omitted when none was named then.

    - `created_at: optional string`

      When this activity occurred.

      format: date-time

    - `organization_id: optional string or null`

      Organization ID this activity is associated with

    - `organization_uuid: optional string or null`

      Organization UUID where the activity occurred. Null when the activity is not tied to an organization (for example, login and logout events or calls to the Compliance API).

    - `runner_pool_id: optional string or null`

      The self-hosted runner pool the session was created on, e.g. "ccpool_01HX...". Null when the session was not created on a self-hosted runner pool, when its pool is not known, and on events recorded before this field was introduced.

  - `CcrSessionDeleted object`

    A Claude Code session was deleted.

    - `type: optional "ccr_session_deleted"`

      default: ccr_session_deleted

    - `actor: APIActor or UserActor or UnauthenticatedUserActor or 9 more`

      - `APIActor object`

        - `type: optional "api_actor"`

          default: api_actor

        - `api_key_id: string`

        - `ip_address: string`

        - `user_agent: string`

      - `UserActor object`

        - `type: optional "user_actor"`

          default: user_actor

        - `email_address: string`

          format: email

        - `ip_address: string`

        - `user_agent: string`

        - `user_id: string`

      - `UnauthenticatedUserActor object`

        - `type: optional "unauthenticated_user_actor"`

          default: unauthenticated_user_actor

        - `ip_address: string`

        - `user_agent: string`

        - `unauthenticated_email_address: optional string or null`

          format: email

      - `AnthropicActor object`

        - `type: optional "anthropic_actor"`

          default: anthropic_actor

        - `email_address: optional string or null`

          format: email

      - `SystemActor object`

        Automated background processing performed by Anthropic systems, acting
        without a user or customer credential.

        - `type: optional "system_actor"`

          default: system_actor

        - `service: optional string or null`

          Name of the automated process that performed the action, when known.

      - `AgentActor object`

        An agent acting under its own identity rather than a user's.

        - `type: optional "agent_actor"`

          default: agent_actor

        - `agent_id: string`

          The agent's ID, such as "cagt_01HX...".

      - `AdminAPIKeyActor object`

        - `type: optional "admin_api_key_actor"`

          default: admin_api_key_actor

        - `admin_api_key_id: string`

        - `ip_address: string`

        - `user_agent: string`

      - `ServiceAccountActor object`

        - `type: optional "service_account_actor"`

          default: service_account_actor

        - `ip_address: string`

        - `service_account_id: string`

        - `user_agent: string`

      - `ScimDirectorySyncActor object`

        - `type: optional "scim_directory_sync_actor"`

          default: scim_directory_sync_actor

        - `directory_id: string`

        - `workos_event_id: string`

        - `idp_connection_type: optional string or null`

      - `FederatedIdentityActor object`

        A federated external workload authenticated via a verified OIDC token.

        Carries the verified issuer, subject, and audience claims from the
        presented JWT.

        - `type: optional "federated_identity_actor"`

          default: federated_identity_actor

        - `issuer: string`

        - `subject: string`

        - `audience: optional array of string`

        - `ip_address: optional string or null`

        - `user_agent: optional string or null`

      - `FederatedActor object`

        An external identity asserted by a trusted provider — a cloud-provider
        gateway or a customer-registered federation issuer — acting without an
        Anthropic-provisioned account or service account.

        - `type: optional "federated_actor"`

          default: federated_actor

        - `provider: Aws or Azure or Gcp or Oidc`

          - `Aws object`

            Asserting party: the AWS account the organization is bound to.

            - `type: optional "aws"`

              default: aws

            - `account_id: string`

            - `signed_principal: string`

              The AWS-signed ARN of the IAM principal that requested the token.

          - `Azure object`

            Asserting party: the Azure subscription the organization is bound to.

            - `type: optional "azure"`

              default: azure

            - `subscription_id: string`

          - `Gcp object`

            Asserting party: the GCP project the organization is bound to.

            - `type: optional "gcp"`

              default: gcp

            - `project_number: string`

          - `Oidc object`

            Asserting party: a customer-registered OIDC federation issuer.

            - `type: optional "oidc"`

              default: oidc

            - `issuer: optional string or null`

              The federation issuer's URL. Null when the presented credential failed verification.

        - `ip_address: optional string or null`

        - `subject: optional string or null`

          The provider's verified identifier for the caller; its form depends on the provider.

        - `user_agent: optional string or null`

      - `AttestedDeviceActor object`

        An attested mobile device authenticated via Apple App Attest.

        - `type: optional "attested_device_actor"`

          default: attested_device_actor

        - `external_client_id: string`

        - `kid_hash: string`

        - `ip_address: optional string or null`

        - `user_agent: optional string or null`

    - `session_id: string`

      The session that was deleted, e.g. "cse_01HX...".

    - `id: optional string`

      Unique identifier for the activity e.g. 'activity_abcd1234'

    - `created_at: optional string`

      When this activity occurred.

      format: date-time

    - `organization_id: optional string or null`

      Organization ID this activity is associated with

    - `organization_uuid: optional string or null`

      Organization UUID where the activity occurred. Null when the activity is not tied to an organization (for example, login and logout events or calls to the Compliance API).

    - `runner_pool_id: optional string or null`

      The self-hosted runner pool the session was on when it was deleted, e.g. "ccpool_01HX...". Null when the session was not on a self-hosted runner pool, when its pool is not known, and on events recorded before this field was introduced.

  - `CcrSessionFeedbackSubmitted object`

    A user sent feedback on a Claude Code session to Anthropic with part of the session's transcript, or with the ID of a model response in it; not every such report produces this activity.

    - `type: optional "ccr_session_feedback_submitted"`

      default: ccr_session_feedback_submitted

    - `actor: APIActor or UserActor or UnauthenticatedUserActor or 9 more`

      - `APIActor object`

        - `type: optional "api_actor"`

          default: api_actor

        - `api_key_id: string`

        - `ip_address: string`

        - `user_agent: string`

      - `UserActor object`

        - `type: optional "user_actor"`

          default: user_actor

        - `email_address: string`

          format: email

        - `ip_address: string`

        - `user_agent: string`

        - `user_id: string`

      - `UnauthenticatedUserActor object`

        - `type: optional "unauthenticated_user_actor"`

          default: unauthenticated_user_actor

        - `ip_address: string`

        - `user_agent: string`

        - `unauthenticated_email_address: optional string or null`

          format: email

      - `AnthropicActor object`

        - `type: optional "anthropic_actor"`

          default: anthropic_actor

        - `email_address: optional string or null`

          format: email

      - `SystemActor object`

        Automated background processing performed by Anthropic systems, acting
        without a user or customer credential.

        - `type: optional "system_actor"`

          default: system_actor

        - `service: optional string or null`

          Name of the automated process that performed the action, when known.

      - `AgentActor object`

        An agent acting under its own identity rather than a user's.

        - `type: optional "agent_actor"`

          default: agent_actor

        - `agent_id: string`

          The agent's ID, such as "cagt_01HX...".

      - `AdminAPIKeyActor object`

        - `type: optional "admin_api_key_actor"`

          default: admin_api_key_actor

        - `admin_api_key_id: string`

        - `ip_address: string`

        - `user_agent: string`

      - `ServiceAccountActor object`

        - `type: optional "service_account_actor"`

          default: service_account_actor

        - `ip_address: string`

        - `service_account_id: string`

        - `user_agent: string`

      - `ScimDirectorySyncActor object`

        - `type: optional "scim_directory_sync_actor"`

          default: scim_directory_sync_actor

        - `directory_id: string`

        - `workos_event_id: string`

        - `idp_connection_type: optional string or null`

      - `FederatedIdentityActor object`

        A federated external workload authenticated via a verified OIDC token.

        Carries the verified issuer, subject, and audience claims from the
        presented JWT.

        - `type: optional "federated_identity_actor"`

          default: federated_identity_actor

        - `issuer: string`

        - `subject: string`

        - `audience: optional array of string`

        - `ip_address: optional string or null`

        - `user_agent: optional string or null`

      - `FederatedActor object`

        An external identity asserted by a trusted provider — a cloud-provider
        gateway or a customer-registered federation issuer — acting without an
        Anthropic-provisioned account or service account.

        - `type: optional "federated_actor"`

          default: federated_actor

        - `provider: Aws or Azure or Gcp or Oidc`

          - `Aws object`

            Asserting party: the AWS account the organization is bound to.

            - `type: optional "aws"`

              default: aws

            - `account_id: string`

            - `signed_principal: string`

              The AWS-signed ARN of the IAM principal that requested the token.

          - `Azure object`

            Asserting party: the Azure subscription the organization is bound to.

            - `type: optional "azure"`

              default: azure

            - `subscription_id: string`

          - `Gcp object`

            Asserting party: the GCP project the organization is bound to.

            - `type: optional "gcp"`

              default: gcp

            - `project_number: string`

          - `Oidc object`

            Asserting party: a customer-registered OIDC federation issuer.

            - `type: optional "oidc"`

              default: oidc

            - `issuer: optional string or null`

              The federation issuer's URL. Null when the presented credential failed verification.

        - `ip_address: optional string or null`

        - `subject: optional string or null`

          The provider's verified identifier for the caller; its form depends on the provider.

        - `user_agent: optional string or null`

      - `AttestedDeviceActor object`

        An attested mobile device authenticated via Apple App Attest.

        - `type: optional "attested_device_actor"`

          default: attested_device_actor

        - `external_client_id: string`

        - `kid_hash: string`

        - `ip_address: optional string or null`

        - `user_agent: optional string or null`

    - `session_id: string`

      The session that the feedback is about, e.g. "cse_01HX...".

    - `id: optional string`

      Unique identifier for the activity e.g. 'activity_abcd1234'

    - `created_at: optional string`

      When this activity occurred.

      format: date-time

    - `organization_id: optional string or null`

      Organization ID this activity is associated with

    - `organization_uuid: optional string or null`

      Organization UUID where the activity occurred. Null when the activity is not tied to an organization (for example, login and logout events or calls to the Compliance API).

  - `CcrSessionFileAdded object`

    A user added a file to a Claude Code session; not every file added to a session produces this activity.

    - `type: optional "ccr_session_file_added"`

      default: ccr_session_file_added

    - `actor: APIActor or UserActor or UnauthenticatedUserActor or 9 more`

      - `APIActor object`

        - `type: optional "api_actor"`

          default: api_actor

        - `api_key_id: string`

        - `ip_address: string`

        - `user_agent: string`

      - `UserActor object`

        - `type: optional "user_actor"`

          default: user_actor

        - `email_address: string`

          format: email

        - `ip_address: string`

        - `user_agent: string`

        - `user_id: string`

      - `UnauthenticatedUserActor object`

        - `type: optional "unauthenticated_user_actor"`

          default: unauthenticated_user_actor

        - `ip_address: string`

        - `user_agent: string`

        - `unauthenticated_email_address: optional string or null`

          format: email

      - `AnthropicActor object`

        - `type: optional "anthropic_actor"`

          default: anthropic_actor

        - `email_address: optional string or null`

          format: email

      - `SystemActor object`

        Automated background processing performed by Anthropic systems, acting
        without a user or customer credential.

        - `type: optional "system_actor"`

          default: system_actor

        - `service: optional string or null`

          Name of the automated process that performed the action, when known.

      - `AgentActor object`

        An agent acting under its own identity rather than a user's.

        - `type: optional "agent_actor"`

          default: agent_actor

        - `agent_id: string`

          The agent's ID, such as "cagt_01HX...".

      - `AdminAPIKeyActor object`

        - `type: optional "admin_api_key_actor"`

          default: admin_api_key_actor

        - `admin_api_key_id: string`

        - `ip_address: string`

        - `user_agent: string`

      - `ServiceAccountActor object`

        - `type: optional "service_account_actor"`

          default: service_account_actor

        - `ip_address: string`

        - `service_account_id: string`

        - `user_agent: string`

      - `ScimDirectorySyncActor object`

        - `type: optional "scim_directory_sync_actor"`

          default: scim_directory_sync_actor

        - `directory_id: string`

        - `workos_event_id: string`

        - `idp_connection_type: optional string or null`

      - `FederatedIdentityActor object`

        A federated external workload authenticated via a verified OIDC token.

        Carries the verified issuer, subject, and audience claims from the
        presented JWT.

        - `type: optional "federated_identity_actor"`

          default: federated_identity_actor

        - `issuer: string`

        - `subject: string`

        - `audience: optional array of string`

        - `ip_address: optional string or null`

        - `user_agent: optional string or null`

      - `FederatedActor object`

        An external identity asserted by a trusted provider — a cloud-provider
        gateway or a customer-registered federation issuer — acting without an
        Anthropic-provisioned account or service account.

        - `type: optional "federated_actor"`

          default: federated_actor

        - `provider: Aws or Azure or Gcp or Oidc`

          - `Aws object`

            Asserting party: the AWS account the organization is bound to.

            - `type: optional "aws"`

              default: aws

            - `account_id: string`

            - `signed_principal: string`

              The AWS-signed ARN of the IAM principal that requested the token.

          - `Azure object`

            Asserting party: the Azure subscription the organization is bound to.

            - `type: optional "azure"`

              default: azure

            - `subscription_id: string`

          - `Gcp object`

            Asserting party: the GCP project the organization is bound to.

            - `type: optional "gcp"`

              default: gcp

            - `project_number: string`

          - `Oidc object`

            Asserting party: a customer-registered OIDC federation issuer.

            - `type: optional "oidc"`

              default: oidc

            - `issuer: optional string or null`

              The federation issuer's URL. Null when the presented credential failed verification.

        - `ip_address: optional string or null`

        - `subject: optional string or null`

          The provider's verified identifier for the caller; its form depends on the provider.

        - `user_agent: optional string or null`

      - `AttestedDeviceActor object`

        An attested mobile device authenticated via Apple App Attest.

        - `type: optional "attested_device_actor"`

          default: attested_device_actor

        - `external_client_id: string`

        - `kid_hash: string`

        - `ip_address: optional string or null`

        - `user_agent: optional string or null`

    - `session_id: string`

      The session that the file was added to, e.g. "cse_01HX...".

    - `id: optional string`

      Unique identifier for the activity e.g. 'activity_abcd1234'

    - `created_at: optional string`

      When this activity occurred.

      format: date-time

    - `file_id: optional string or null`

      The Files API file that was added, e.g. "file_01HX...". The platform_file_uploaded activity for this file carries the same ID. Omitted when the file was not uploaded through the Files API.

    - `organization_id: optional string or null`

      Organization ID this activity is associated with

    - `organization_uuid: optional string or null`

      Organization UUID where the activity occurred. Null when the activity is not tied to an organization (for example, login and logout events or calls to the Compliance API).

    - `size_bytes: optional number or null`

      Size of the file in bytes. Omitted if it is not known.

  - `CcrSessionTagsUpdated object`

    The tags on a Claude Code session were changed: a value was set or changed for some tag keys, or removed for others.

    - `type: optional "ccr_session_tags_updated"`

      default: ccr_session_tags_updated

    - `actor: APIActor or UserActor or UnauthenticatedUserActor or 9 more`

      - `APIActor object`

        - `type: optional "api_actor"`

          default: api_actor

        - `api_key_id: string`

        - `ip_address: string`

        - `user_agent: string`

      - `UserActor object`

        - `type: optional "user_actor"`

          default: user_actor

        - `email_address: string`

          format: email

        - `ip_address: string`

        - `user_agent: string`

        - `user_id: string`

      - `UnauthenticatedUserActor object`

        - `type: optional "unauthenticated_user_actor"`

          default: unauthenticated_user_actor

        - `ip_address: string`

        - `user_agent: string`

        - `unauthenticated_email_address: optional string or null`

          format: email

      - `AnthropicActor object`

        - `type: optional "anthropic_actor"`

          default: anthropic_actor

        - `email_address: optional string or null`

          format: email

      - `SystemActor object`

        Automated background processing performed by Anthropic systems, acting
        without a user or customer credential.

        - `type: optional "system_actor"`

          default: system_actor

        - `service: optional string or null`

          Name of the automated process that performed the action, when known.

      - `AgentActor object`

        An agent acting under its own identity rather than a user's.

        - `type: optional "agent_actor"`

          default: agent_actor

        - `agent_id: string`

          The agent's ID, such as "cagt_01HX...".

      - `AdminAPIKeyActor object`

        - `type: optional "admin_api_key_actor"`

          default: admin_api_key_actor

        - `admin_api_key_id: string`

        - `ip_address: string`

        - `user_agent: string`

      - `ServiceAccountActor object`

        - `type: optional "service_account_actor"`

          default: service_account_actor

        - `ip_address: string`

        - `service_account_id: string`

        - `user_agent: string`

      - `ScimDirectorySyncActor object`

        - `type: optional "scim_directory_sync_actor"`

          default: scim_directory_sync_actor

        - `directory_id: string`

        - `workos_event_id: string`

        - `idp_connection_type: optional string or null`

      - `FederatedIdentityActor object`

        A federated external workload authenticated via a verified OIDC token.

        Carries the verified issuer, subject, and audience claims from the
        presented JWT.

        - `type: optional "federated_identity_actor"`

          default: federated_identity_actor

        - `issuer: string`

        - `subject: string`

        - `audience: optional array of string`

        - `ip_address: optional string or null`

        - `user_agent: optional string or null`

      - `FederatedActor object`

        An external identity asserted by a trusted provider — a cloud-provider
        gateway or a customer-registered federation issuer — acting without an
        Anthropic-provisioned account or service account.

        - `type: optional "federated_actor"`

          default: federated_actor

        - `provider: Aws or Azure or Gcp or Oidc`

          - `Aws object`

            Asserting party: the AWS account the organization is bound to.

            - `type: optional "aws"`

              default: aws

            - `account_id: string`

            - `signed_principal: string`

              The AWS-signed ARN of the IAM principal that requested the token.

          - `Azure object`

            Asserting party: the Azure subscription the organization is bound to.

            - `type: optional "azure"`

              default: azure

            - `subscription_id: string`

          - `Gcp object`

            Asserting party: the GCP project the organization is bound to.

            - `type: optional "gcp"`

              default: gcp

            - `project_number: string`

          - `Oidc object`

            Asserting party: a customer-registered OIDC federation issuer.

            - `type: optional "oidc"`

              default: oidc

            - `issuer: optional string or null`

              The federation issuer's URL. Null when the presented credential failed verification.

        - `ip_address: optional string or null`

        - `subject: optional string or null`

          The provider's verified identifier for the caller; its form depends on the provider.

        - `user_agent: optional string or null`

      - `AttestedDeviceActor object`

        An attested mobile device authenticated via Apple App Attest.

        - `type: optional "attested_device_actor"`

          default: attested_device_actor

        - `external_client_id: string`

        - `kid_hash: string`

        - `ip_address: optional string or null`

        - `user_agent: optional string or null`

    - `session_id: string`

      The session, e.g. "cse_01HX...".

    - `id: optional string`

      Unique identifier for the activity e.g. 'activity_abcd1234'

    - `created_at: optional string`

      When this activity occurred.

      format: date-time

    - `organization_id: optional string or null`

      Organization ID this activity is associated with

    - `organization_uuid: optional string or null`

      Organization UUID where the activity occurred. Null when the activity is not tied to an organization (for example, login and logout events or calls to the Compliance API).

    - `removed_claude_project_tag_key_ids: optional array of string`

      Tagged IDs of the tag keys whose value was removed from the session.

    - `set_claude_project_tag_key_ids: optional array of string`

      Tagged IDs of the tag keys whose value on the session was set or changed.

  - `CcrSessionUpdated object`

    A Claude Code session's settings were updated.

    - `type: optional "ccr_session_updated"`

      default: ccr_session_updated

    - `actor: APIActor or UserActor or UnauthenticatedUserActor or 9 more`

      - `APIActor object`

        - `type: optional "api_actor"`

          default: api_actor

        - `api_key_id: string`

        - `ip_address: string`

        - `user_agent: string`

      - `UserActor object`

        - `type: optional "user_actor"`

          default: user_actor

        - `email_address: string`

          format: email

        - `ip_address: string`

        - `user_agent: string`

        - `user_id: string`

      - `UnauthenticatedUserActor object`

        - `type: optional "unauthenticated_user_actor"`

          default: unauthenticated_user_actor

        - `ip_address: string`

        - `user_agent: string`

        - `unauthenticated_email_address: optional string or null`

          format: email

      - `AnthropicActor object`

        - `type: optional "anthropic_actor"`

          default: anthropic_actor

        - `email_address: optional string or null`

          format: email

      - `SystemActor object`

        Automated background processing performed by Anthropic systems, acting
        without a user or customer credential.

        - `type: optional "system_actor"`

          default: system_actor

        - `service: optional string or null`

          Name of the automated process that performed the action, when known.

      - `AgentActor object`

        An agent acting under its own identity rather than a user's.

        - `type: optional "agent_actor"`

          default: agent_actor

        - `agent_id: string`

          The agent's ID, such as "cagt_01HX...".

      - `AdminAPIKeyActor object`

        - `type: optional "admin_api_key_actor"`

          default: admin_api_key_actor

        - `admin_api_key_id: string`

        - `ip_address: string`

        - `user_agent: string`

      - `ServiceAccountActor object`

        - `type: optional "service_account_actor"`

          default: service_account_actor

        - `ip_address: string`

        - `service_account_id: string`

        - `user_agent: string`

      - `ScimDirectorySyncActor object`

        - `type: optional "scim_directory_sync_actor"`

          default: scim_directory_sync_actor

        - `directory_id: string`

        - `workos_event_id: string`

        - `idp_connection_type: optional string or null`

      - `FederatedIdentityActor object`

        A federated external workload authenticated via a verified OIDC token.

        Carries the verified issuer, subject, and audience claims from the
        presented JWT.

        - `type: optional "federated_identity_actor"`

          default: federated_identity_actor

        - `issuer: string`

        - `subject: string`

        - `audience: optional array of string`

        - `ip_address: optional string or null`

        - `user_agent: optional string or null`

      - `FederatedActor object`

        An external identity asserted by a trusted provider — a cloud-provider
        gateway or a customer-registered federation issuer — acting without an
        Anthropic-provisioned account or service account.

        - `type: optional "federated_actor"`

          default: federated_actor

        - `provider: Aws or Azure or Gcp or Oidc`

          - `Aws object`

            Asserting party: the AWS account the organization is bound to.

            - `type: optional "aws"`

              default: aws

            - `account_id: string`

            - `signed_principal: string`

              The AWS-signed ARN of the IAM principal that requested the token.

          - `Azure object`

            Asserting party: the Azure subscription the organization is bound to.

            - `type: optional "azure"`

              default: azure

            - `subscription_id: string`

          - `Gcp object`

            Asserting party: the GCP project the organization is bound to.

            - `type: optional "gcp"`

              default: gcp

            - `project_number: string`

          - `Oidc object`

            Asserting party: a customer-registered OIDC federation issuer.

            - `type: optional "oidc"`

              default: oidc

            - `issuer: optional string or null`

              The federation issuer's URL. Null when the presented credential failed verification.

        - `ip_address: optional string or null`

        - `subject: optional string or null`

          The provider's verified identifier for the caller; its form depends on the provider.

        - `user_agent: optional string or null`

      - `AttestedDeviceActor object`

        An attested mobile device authenticated via Apple App Attest.

        - `type: optional "attested_device_actor"`

          default: attested_device_actor

        - `external_client_id: string`

        - `kid_hash: string`

        - `ip_address: optional string or null`

        - `user_agent: optional string or null`

    - `session_id: string`

      The session that was updated, e.g. "cse_01HX...".

    - `id: optional string`

      Unique identifier for the activity e.g. 'activity_abcd1234'

    - `created_at: optional string`

      When this activity occurred.

      format: date-time

    - `organization_id: optional string or null`

      Organization ID this activity is associated with

    - `organization_uuid: optional string or null`

      Organization UUID where the activity occurred. Null when the activity is not tied to an organization (for example, login and logout events or calls to the Compliance API).

    - `runner_pool_id: optional string or null`

      The self-hosted runner pool the session was on when it was updated, e.g. "ccpool_01HX...". Null when the session was not on a self-hosted runner pool, when its pool is not known, and on events recorded before this field was introduced.

    - `updated_fields: optional array of string`

      Names of the fields included in the update, e.g. "add_tags", "remove_tags".

  - `CcrSlackChannelJoined object`

    Claude's Slack app joined a public Slack channel at an organization administrator's request.

    - `type: optional "ccr_slack_channel_joined"`

      default: ccr_slack_channel_joined

    - `actor: APIActor or UserActor or UnauthenticatedUserActor or 9 more`

      - `APIActor object`

        - `type: optional "api_actor"`

          default: api_actor

        - `api_key_id: string`

        - `ip_address: string`

        - `user_agent: string`

      - `UserActor object`

        - `type: optional "user_actor"`

          default: user_actor

        - `email_address: string`

          format: email

        - `ip_address: string`

        - `user_agent: string`

        - `user_id: string`

      - `UnauthenticatedUserActor object`

        - `type: optional "unauthenticated_user_actor"`

          default: unauthenticated_user_actor

        - `ip_address: string`

        - `user_agent: string`

        - `unauthenticated_email_address: optional string or null`

          format: email

      - `AnthropicActor object`

        - `type: optional "anthropic_actor"`

          default: anthropic_actor

        - `email_address: optional string or null`

          format: email

      - `SystemActor object`

        Automated background processing performed by Anthropic systems, acting
        without a user or customer credential.

        - `type: optional "system_actor"`

          default: system_actor

        - `service: optional string or null`

          Name of the automated process that performed the action, when known.

      - `AgentActor object`

        An agent acting under its own identity rather than a user's.

        - `type: optional "agent_actor"`

          default: agent_actor

        - `agent_id: string`

          The agent's ID, such as "cagt_01HX...".

      - `AdminAPIKeyActor object`

        - `type: optional "admin_api_key_actor"`

          default: admin_api_key_actor

        - `admin_api_key_id: string`

        - `ip_address: string`

        - `user_agent: string`

      - `ServiceAccountActor object`

        - `type: optional "service_account_actor"`

          default: service_account_actor

        - `ip_address: string`

        - `service_account_id: string`

        - `user_agent: string`

      - `ScimDirectorySyncActor object`

        - `type: optional "scim_directory_sync_actor"`

          default: scim_directory_sync_actor

        - `directory_id: string`

        - `workos_event_id: string`

        - `idp_connection_type: optional string or null`

      - `FederatedIdentityActor object`

        A federated external workload authenticated via a verified OIDC token.

        Carries the verified issuer, subject, and audience claims from the
        presented JWT.

        - `type: optional "federated_identity_actor"`

          default: federated_identity_actor

        - `issuer: string`

        - `subject: string`

        - `audience: optional array of string`

        - `ip_address: optional string or null`

        - `user_agent: optional string or null`

      - `FederatedActor object`

        An external identity asserted by a trusted provider — a cloud-provider
        gateway or a customer-registered federation issuer — acting without an
        Anthropic-provisioned account or service account.

        - `type: optional "federated_actor"`

          default: federated_actor

        - `provider: Aws or Azure or Gcp or Oidc`

          - `Aws object`

            Asserting party: the AWS account the organization is bound to.

            - `type: optional "aws"`

              default: aws

            - `account_id: string`

            - `signed_principal: string`

              The AWS-signed ARN of the IAM principal that requested the token.

          - `Azure object`

            Asserting party: the Azure subscription the organization is bound to.

            - `type: optional "azure"`

              default: azure

            - `subscription_id: string`

          - `Gcp object`

            Asserting party: the GCP project the organization is bound to.

            - `type: optional "gcp"`

              default: gcp

            - `project_number: string`

          - `Oidc object`

            Asserting party: a customer-registered OIDC federation issuer.

            - `type: optional "oidc"`

              default: oidc

            - `issuer: optional string or null`

              The federation issuer's URL. Null when the presented credential failed verification.

        - `ip_address: optional string or null`

        - `subject: optional string or null`

          The provider's verified identifier for the caller; its form depends on the provider.

        - `user_agent: optional string or null`

      - `AttestedDeviceActor object`

        An attested mobile device authenticated via Apple App Attest.

        - `type: optional "attested_device_actor"`

          default: attested_device_actor

        - `external_client_id: string`

        - `kid_hash: string`

        - `ip_address: optional string or null`

        - `user_agent: optional string or null`

    - `slack_channel_id: string`

      The Slack channel the app joined, e.g. "C01ABC...".

    - `slack_team_id: string`

      The Slack workspace containing the channel, e.g. "T01ABC...".

    - `id: optional string`

      Unique identifier for the activity e.g. 'activity_abcd1234'

    - `created_at: optional string`

      When this activity occurred.

      format: date-time

    - `organization_id: optional string or null`

      Organization ID this activity is associated with

    - `organization_uuid: optional string or null`

      Organization UUID where the activity occurred. Null when the activity is not tied to an organization (for example, login and logout events or calls to the Compliance API).

  - `ClaudeChatSettingsUpdated object`

    User updated the settings for a conversation.

    - `type: optional "claude_chat_settings_updated"`

      default: claude_chat_settings_updated

    - `actor: APIActor or UserActor or UnauthenticatedUserActor or 9 more`

      - `APIActor object`

        - `type: optional "api_actor"`

          default: api_actor

        - `api_key_id: string`

        - `ip_address: string`

        - `user_agent: string`

      - `UserActor object`

        - `type: optional "user_actor"`

          default: user_actor

        - `email_address: string`

          format: email

        - `ip_address: string`

        - `user_agent: string`

        - `user_id: string`

      - `UnauthenticatedUserActor object`

        - `type: optional "unauthenticated_user_actor"`

          default: unauthenticated_user_actor

        - `ip_address: string`

        - `user_agent: string`

        - `unauthenticated_email_address: optional string or null`

          format: email

      - `AnthropicActor object`

        - `type: optional "anthropic_actor"`

          default: anthropic_actor

        - `email_address: optional string or null`

          format: email

      - `SystemActor object`

        Automated background processing performed by Anthropic systems, acting
        without a user or customer credential.

        - `type: optional "system_actor"`

          default: system_actor

        - `service: optional string or null`

          Name of the automated process that performed the action, when known.

      - `AgentActor object`

        An agent acting under its own identity rather than a user's.

        - `type: optional "agent_actor"`

          default: agent_actor

        - `agent_id: string`

          The agent's ID, such as "cagt_01HX...".

      - `AdminAPIKeyActor object`

        - `type: optional "admin_api_key_actor"`

          default: admin_api_key_actor

        - `admin_api_key_id: string`

        - `ip_address: string`

        - `user_agent: string`

      - `ServiceAccountActor object`

        - `type: optional "service_account_actor"`

          default: service_account_actor

        - `ip_address: string`

        - `service_account_id: string`

        - `user_agent: string`

      - `ScimDirectorySyncActor object`

        - `type: optional "scim_directory_sync_actor"`

          default: scim_directory_sync_actor

        - `directory_id: string`

        - `workos_event_id: string`

        - `idp_connection_type: optional string or null`

      - `FederatedIdentityActor object`

        A federated external workload authenticated via a verified OIDC token.

        Carries the verified issuer, subject, and audience claims from the
        presented JWT.

        - `type: optional "federated_identity_actor"`

          default: federated_identity_actor

        - `issuer: string`

        - `subject: string`

        - `audience: optional array of string`

        - `ip_address: optional string or null`

        - `user_agent: optional string or null`

      - `FederatedActor object`

        An external identity asserted by a trusted provider — a cloud-provider
        gateway or a customer-registered federation issuer — acting without an
        Anthropic-provisioned account or service account.

        - `type: optional "federated_actor"`

          default: federated_actor

        - `provider: Aws or Azure or Gcp or Oidc`

          - `Aws object`

            Asserting party: the AWS account the organization is bound to.

            - `type: optional "aws"`

              default: aws

            - `account_id: string`

            - `signed_principal: string`

              The AWS-signed ARN of the IAM principal that requested the token.

          - `Azure object`

            Asserting party: the Azure subscription the organization is bound to.

            - `type: optional "azure"`

              default: azure

            - `subscription_id: string`

          - `Gcp object`

            Asserting party: the GCP project the organization is bound to.

            - `type: optional "gcp"`

              default: gcp

            - `project_number: string`

          - `Oidc object`

            Asserting party: a customer-registered OIDC federation issuer.

            - `type: optional "oidc"`

              default: oidc

            - `issuer: optional string or null`

              The federation issuer's URL. Null when the presented credential failed verification.

        - `ip_address: optional string or null`

        - `subject: optional string or null`

          The provider's verified identifier for the caller; its form depends on the provider.

        - `user_agent: optional string or null`

      - `AttestedDeviceActor object`

        An attested mobile device authenticated via Apple App Attest.

        - `type: optional "attested_device_actor"`

          default: attested_device_actor

        - `external_client_id: string`

        - `kid_hash: string`

        - `ip_address: optional string or null`

        - `user_agent: optional string or null`

    - `claude_chat_id: string`

      Tagged ID of the conversation whose settings were updated, e.g. "claude_chat_01HX...".

    - `id: optional string`

      Unique identifier for the activity e.g. 'activity_abcd1234'

    - `claude_project_id: optional string or null`

      Project ID this chat belongs to, if any

    - `created_at: optional string`

      When this activity occurred.

      format: date-time

    - `organization_id: optional string or null`

      Organization ID this activity is associated with

    - `organization_uuid: optional string or null`

      Organization UUID where the activity occurred. Null when the activity is not tied to an organization (for example, login and logout events or calls to the Compliance API).

  - `ClaudeChatSnapshotCreated object`

    User created/shared a chat snapshot.

    - `type: optional "claude_chat_snapshot_created"`

      default: claude_chat_snapshot_created

    - `actor: APIActor or UserActor or UnauthenticatedUserActor or 9 more`

      - `APIActor object`

        - `type: optional "api_actor"`

          default: api_actor

        - `api_key_id: string`

        - `ip_address: string`

        - `user_agent: string`

      - `UserActor object`

        - `type: optional "user_actor"`

          default: user_actor

        - `email_address: string`

          format: email

        - `ip_address: string`

        - `user_agent: string`

        - `user_id: string`

      - `UnauthenticatedUserActor object`

        - `type: optional "unauthenticated_user_actor"`

          default: unauthenticated_user_actor

        - `ip_address: string`

        - `user_agent: string`

        - `unauthenticated_email_address: optional string or null`

          format: email

      - `AnthropicActor object`

        - `type: optional "anthropic_actor"`

          default: anthropic_actor

        - `email_address: optional string or null`

          format: email

      - `SystemActor object`

        Automated background processing performed by Anthropic systems, acting
        without a user or customer credential.

        - `type: optional "system_actor"`

          default: system_actor

        - `service: optional string or null`

          Name of the automated process that performed the action, when known.

      - `AgentActor object`

        An agent acting under its own identity rather than a user's.

        - `type: optional "agent_actor"`

          default: agent_actor

        - `agent_id: string`

          The agent's ID, such as "cagt_01HX...".

      - `AdminAPIKeyActor object`

        - `type: optional "admin_api_key_actor"`

          default: admin_api_key_actor

        - `admin_api_key_id: string`

        - `ip_address: string`

        - `user_agent: string`

      - `ServiceAccountActor object`

        - `type: optional "service_account_actor"`

          default: service_account_actor

        - `ip_address: string`

        - `service_account_id: string`

        - `user_agent: string`

      - `ScimDirectorySyncActor object`

        - `type: optional "scim_directory_sync_actor"`

          default: scim_directory_sync_actor

        - `directory_id: string`

        - `workos_event_id: string`

        - `idp_connection_type: optional string or null`

      - `FederatedIdentityActor object`

        A federated external workload authenticated via a verified OIDC token.

        Carries the verified issuer, subject, and audience claims from the
        presented JWT.

        - `type: optional "federated_identity_actor"`

          default: federated_identity_actor

        - `issuer: string`

        - `subject: string`

        - `audience: optional array of string`

        - `ip_address: optional string or null`

        - `user_agent: optional string or null`

      - `FederatedActor object`

        An external identity asserted by a trusted provider — a cloud-provider
        gateway or a customer-registered federation issuer — acting without an
        Anthropic-provisioned account or service account.

        - `type: optional "federated_actor"`

          default: federated_actor

        - `provider: Aws or Azure or Gcp or Oidc`

          - `Aws object`

            Asserting party: the AWS account the organization is bound to.

            - `type: optional "aws"`

              default: aws

            - `account_id: string`

            - `signed_principal: string`

              The AWS-signed ARN of the IAM principal that requested the token.

          - `Azure object`

            Asserting party: the Azure subscription the organization is bound to.

            - `type: optional "azure"`

              default: azure

            - `subscription_id: string`

          - `Gcp object`

            Asserting party: the GCP project the organization is bound to.

            - `type: optional "gcp"`

              default: gcp

            - `project_number: string`

          - `Oidc object`

            Asserting party: a customer-registered OIDC federation issuer.

            - `type: optional "oidc"`

              default: oidc

            - `issuer: optional string or null`

              The federation issuer's URL. Null when the presented credential failed verification.

        - `ip_address: optional string or null`

        - `subject: optional string or null`

          The provider's verified identifier for the caller; its form depends on the provider.

        - `user_agent: optional string or null`

      - `AttestedDeviceActor object`

        An attested mobile device authenticated via Apple App Attest.

        - `type: optional "attested_device_actor"`

          default: attested_device_actor

        - `external_client_id: string`

        - `kid_hash: string`

        - `ip_address: optional string or null`

        - `user_agent: optional string or null`

    - `claude_chat_id: string`

    - `claude_chat_snapshot_id: string`

    - `id: optional string`

      Unique identifier for the activity e.g. 'activity_abcd1234'

    - `created_at: optional string`

      When this activity occurred.

      format: date-time

    - `organization_id: optional string or null`

      Organization ID this activity is associated with

    - `organization_uuid: optional string or null`

      Organization UUID where the activity occurred. Null when the activity is not tied to an organization (for example, login and logout events or calls to the Compliance API).

  - `ClaudeChatSnapshotDeleted object`

    User deleted/unshared a chat snapshot.

    - `type: optional "claude_chat_snapshot_deleted"`

      default: claude_chat_snapshot_deleted

    - `actor: APIActor or UserActor or UnauthenticatedUserActor or 9 more`

      - `APIActor object`

        - `type: optional "api_actor"`

          default: api_actor

        - `api_key_id: string`

        - `ip_address: string`

        - `user_agent: string`

      - `UserActor object`

        - `type: optional "user_actor"`

          default: user_actor

        - `email_address: string`

          format: email

        - `ip_address: string`

        - `user_agent: string`

        - `user_id: string`

      - `UnauthenticatedUserActor object`

        - `type: optional "unauthenticated_user_actor"`

          default: unauthenticated_user_actor

        - `ip_address: string`

        - `user_agent: string`

        - `unauthenticated_email_address: optional string or null`

          format: email

      - `AnthropicActor object`

        - `type: optional "anthropic_actor"`

          default: anthropic_actor

        - `email_address: optional string or null`

          format: email

      - `SystemActor object`

        Automated background processing performed by Anthropic systems, acting
        without a user or customer credential.

        - `type: optional "system_actor"`

          default: system_actor

        - `service: optional string or null`

          Name of the automated process that performed the action, when known.

      - `AgentActor object`

        An agent acting under its own identity rather than a user's.

        - `type: optional "agent_actor"`

          default: agent_actor

        - `agent_id: string`

          The agent's ID, such as "cagt_01HX...".

      - `AdminAPIKeyActor object`

        - `type: optional "admin_api_key_actor"`

          default: admin_api_key_actor

        - `admin_api_key_id: string`

        - `ip_address: string`

        - `user_agent: string`

      - `ServiceAccountActor object`

        - `type: optional "service_account_actor"`

          default: service_account_actor

        - `ip_address: string`

        - `service_account_id: string`

        - `user_agent: string`

      - `ScimDirectorySyncActor object`

        - `type: optional "scim_directory_sync_actor"`

          default: scim_directory_sync_actor

        - `directory_id: string`

        - `workos_event_id: string`

        - `idp_connection_type: optional string or null`

      - `FederatedIdentityActor object`

        A federated external workload authenticated via a verified OIDC token.

        Carries the verified issuer, subject, and audience claims from the
        presented JWT.

        - `type: optional "federated_identity_actor"`

          default: federated_identity_actor

        - `issuer: string`

        - `subject: string`

        - `audience: optional array of string`

        - `ip_address: optional string or null`

        - `user_agent: optional string or null`

      - `FederatedActor object`

        An external identity asserted by a trusted provider — a cloud-provider
        gateway or a customer-registered federation issuer — acting without an
        Anthropic-provisioned account or service account.

        - `type: optional "federated_actor"`

          default: federated_actor

        - `provider: Aws or Azure or Gcp or Oidc`

          - `Aws object`

            Asserting party: the AWS account the organization is bound to.

            - `type: optional "aws"`

              default: aws

            - `account_id: string`

            - `signed_principal: string`

              The AWS-signed ARN of the IAM principal that requested the token.

          - `Azure object`

            Asserting party: the Azure subscription the organization is bound to.

            - `type: optional "azure"`

              default: azure

            - `subscription_id: string`

          - `Gcp object`

            Asserting party: the GCP project the organization is bound to.

            - `type: optional "gcp"`

              default: gcp

            - `project_number: string`

          - `Oidc object`

            Asserting party: a customer-registered OIDC federation issuer.

            - `type: optional "oidc"`

              default: oidc

            - `issuer: optional string or null`

              The federation issuer's URL. Null when the presented credential failed verification.

        - `ip_address: optional string or null`

        - `subject: optional string or null`

          The provider's verified identifier for the caller; its form depends on the provider.

        - `user_agent: optional string or null`

      - `AttestedDeviceActor object`

        An attested mobile device authenticated via Apple App Attest.

        - `type: optional "attested_device_actor"`

          default: attested_device_actor

        - `external_client_id: string`

        - `kid_hash: string`

        - `ip_address: optional string or null`

        - `user_agent: optional string or null`

    - `claude_chat_snapshot_id: string`

    - `id: optional string`

      Unique identifier for the activity e.g. 'activity_abcd1234'

    - `claude_chat_id: optional string or null`

    - `created_at: optional string`

      When this activity occurred.

      format: date-time

    - `organization_id: optional string or null`

      Organization ID this activity is associated with

    - `organization_uuid: optional string or null`

      Organization UUID where the activity occurred. Null when the activity is not tied to an organization (for example, login and logout events or calls to the Compliance API).

  - `ClaudeChatSnapshotViewed object`

    User viewed a chat snapshot (authenticated or public/unauthenticated).

    - `type: optional "claude_chat_snapshot_viewed"`

      default: claude_chat_snapshot_viewed

    - `actor: APIActor or UserActor or UnauthenticatedUserActor or 9 more`

      - `APIActor object`

        - `type: optional "api_actor"`

          default: api_actor

        - `api_key_id: string`

        - `ip_address: string`

        - `user_agent: string`

      - `UserActor object`

        - `type: optional "user_actor"`

          default: user_actor

        - `email_address: string`

          format: email

        - `ip_address: string`

        - `user_agent: string`

        - `user_id: string`

      - `UnauthenticatedUserActor object`

        - `type: optional "unauthenticated_user_actor"`

          default: unauthenticated_user_actor

        - `ip_address: string`

        - `user_agent: string`

        - `unauthenticated_email_address: optional string or null`

          format: email

      - `AnthropicActor object`

        - `type: optional "anthropic_actor"`

          default: anthropic_actor

        - `email_address: optional string or null`

          format: email

      - `SystemActor object`

        Automated background processing performed by Anthropic systems, acting
        without a user or customer credential.

        - `type: optional "system_actor"`

          default: system_actor

        - `service: optional string or null`

          Name of the automated process that performed the action, when known.

      - `AgentActor object`

        An agent acting under its own identity rather than a user's.

        - `type: optional "agent_actor"`

          default: agent_actor

        - `agent_id: string`

          The agent's ID, such as "cagt_01HX...".

      - `AdminAPIKeyActor object`

        - `type: optional "admin_api_key_actor"`

          default: admin_api_key_actor

        - `admin_api_key_id: string`

        - `ip_address: string`

        - `user_agent: string`

      - `ServiceAccountActor object`

        - `type: optional "service_account_actor"`

          default: service_account_actor

        - `ip_address: string`

        - `service_account_id: string`

        - `user_agent: string`

      - `ScimDirectorySyncActor object`

        - `type: optional "scim_directory_sync_actor"`

          default: scim_directory_sync_actor

        - `directory_id: string`

        - `workos_event_id: string`

        - `idp_connection_type: optional string or null`

      - `FederatedIdentityActor object`

        A federated external workload authenticated via a verified OIDC token.

        Carries the verified issuer, subject, and audience claims from the
        presented JWT.

        - `type: optional "federated_identity_actor"`

          default: federated_identity_actor

        - `issuer: string`

        - `subject: string`

        - `audience: optional array of string`

        - `ip_address: optional string or null`

        - `user_agent: optional string or null`

      - `FederatedActor object`

        An external identity asserted by a trusted provider — a cloud-provider
        gateway or a customer-registered federation issuer — acting without an
        Anthropic-provisioned account or service account.

        - `type: optional "federated_actor"`

          default: federated_actor

        - `provider: Aws or Azure or Gcp or Oidc`

          - `Aws object`

            Asserting party: the AWS account the organization is bound to.

            - `type: optional "aws"`

              default: aws

            - `account_id: string`

            - `signed_principal: string`

              The AWS-signed ARN of the IAM principal that requested the token.

          - `Azure object`

            Asserting party: the Azure subscription the organization is bound to.

            - `type: optional "azure"`

              default: azure

            - `subscription_id: string`

          - `Gcp object`

            Asserting party: the GCP project the organization is bound to.

            - `type: optional "gcp"`

              default: gcp

            - `project_number: string`

          - `Oidc object`

            Asserting party: a customer-registered OIDC federation issuer.

            - `type: optional "oidc"`

              default: oidc

            - `issuer: optional string or null`

              The federation issuer's URL. Null when the presented credential failed verification.

        - `ip_address: optional string or null`

        - `subject: optional string or null`

          The provider's verified identifier for the caller; its form depends on the provider.

        - `user_agent: optional string or null`

      - `AttestedDeviceActor object`

        An attested mobile device authenticated via Apple App Attest.

        - `type: optional "attested_device_actor"`

          default: attested_device_actor

        - `external_client_id: string`

        - `kid_hash: string`

        - `ip_address: optional string or null`

        - `user_agent: optional string or null`

    - `claude_chat_snapshot_id: string`

    - `id: optional string`

      Unique identifier for the activity e.g. 'activity_abcd1234'

    - `claude_chat_id: optional string or null`

    - `created_at: optional string`

      When this activity occurred.

      format: date-time

    - `organization_id: optional string or null`

      Organization ID this activity is associated with

    - `organization_uuid: optional string or null`

      Organization UUID where the activity occurred. Null when the activity is not tied to an organization (for example, login and logout events or calls to the Compliance API).

  - `ClaudeArtifactConnectorShareCreated object`

    A member turned on Live sharing for one of their connectors on an artifact. The calls they approved run with their access when other people view the artifact, as the organization's sharing settings allow. Results can be saved in the artifact.

    - `type: optional "claude_artifact_connector_share_created"`

      default: claude_artifact_connector_share_created

    - `action: "created" or "replaced" or "unspecified"`

      Whether this share was new (`created`) or took the place of the member's earlier share of this connector on this artifact, with a new set of approved calls (`replaced`). Values may be added over time; treat an unrecognized value as `created`. `unspecified` is never emitted.

      - `"created"`

      - `"replaced"`

      - `"unspecified"`

    - `actor: APIActor or UserActor or UnauthenticatedUserActor or 9 more`

      - `APIActor object`

        - `type: optional "api_actor"`

          default: api_actor

        - `api_key_id: string`

        - `ip_address: string`

        - `user_agent: string`

      - `UserActor object`

        - `type: optional "user_actor"`

          default: user_actor

        - `email_address: string`

          format: email

        - `ip_address: string`

        - `user_agent: string`

        - `user_id: string`

      - `UnauthenticatedUserActor object`

        - `type: optional "unauthenticated_user_actor"`

          default: unauthenticated_user_actor

        - `ip_address: string`

        - `user_agent: string`

        - `unauthenticated_email_address: optional string or null`

          format: email

      - `AnthropicActor object`

        - `type: optional "anthropic_actor"`

          default: anthropic_actor

        - `email_address: optional string or null`

          format: email

      - `SystemActor object`

        Automated background processing performed by Anthropic systems, acting
        without a user or customer credential.

        - `type: optional "system_actor"`

          default: system_actor

        - `service: optional string or null`

          Name of the automated process that performed the action, when known.

      - `AgentActor object`

        An agent acting under its own identity rather than a user's.

        - `type: optional "agent_actor"`

          default: agent_actor

        - `agent_id: string`

          The agent's ID, such as "cagt_01HX...".

      - `AdminAPIKeyActor object`

        - `type: optional "admin_api_key_actor"`

          default: admin_api_key_actor

        - `admin_api_key_id: string`

        - `ip_address: string`

        - `user_agent: string`

      - `ServiceAccountActor object`

        - `type: optional "service_account_actor"`

          default: service_account_actor

        - `ip_address: string`

        - `service_account_id: string`

        - `user_agent: string`

      - `ScimDirectorySyncActor object`

        - `type: optional "scim_directory_sync_actor"`

          default: scim_directory_sync_actor

        - `directory_id: string`

        - `workos_event_id: string`

        - `idp_connection_type: optional string or null`

      - `FederatedIdentityActor object`

        A federated external workload authenticated via a verified OIDC token.

        Carries the verified issuer, subject, and audience claims from the
        presented JWT.

        - `type: optional "federated_identity_actor"`

          default: federated_identity_actor

        - `issuer: string`

        - `subject: string`

        - `audience: optional array of string`

        - `ip_address: optional string or null`

        - `user_agent: optional string or null`

      - `FederatedActor object`

        An external identity asserted by a trusted provider — a cloud-provider
        gateway or a customer-registered federation issuer — acting without an
        Anthropic-provisioned account or service account.

        - `type: optional "federated_actor"`

          default: federated_actor

        - `provider: Aws or Azure or Gcp or Oidc`

          - `Aws object`

            Asserting party: the AWS account the organization is bound to.

            - `type: optional "aws"`

              default: aws

            - `account_id: string`

            - `signed_principal: string`

              The AWS-signed ARN of the IAM principal that requested the token.

          - `Azure object`

            Asserting party: the Azure subscription the organization is bound to.

            - `type: optional "azure"`

              default: azure

            - `subscription_id: string`

          - `Gcp object`

            Asserting party: the GCP project the organization is bound to.

            - `type: optional "gcp"`

              default: gcp

            - `project_number: string`

          - `Oidc object`

            Asserting party: a customer-registered OIDC federation issuer.

            - `type: optional "oidc"`

              default: oidc

            - `issuer: optional string or null`

              The federation issuer's URL. Null when the presented credential failed verification.

        - `ip_address: optional string or null`

        - `subject: optional string or null`

          The provider's verified identifier for the caller; its form depends on the provider.

        - `user_agent: optional string or null`

      - `AttestedDeviceActor object`

        An attested mobile device authenticated via Apple App Attest.

        - `type: optional "attested_device_actor"`

          default: attested_device_actor

        - `external_client_id: string`

        - `kid_hash: string`

        - `ip_address: optional string or null`

        - `user_agent: optional string or null`

    - `approved_call_count: number`

      The number of distinct connector calls the member approved in this share; the calls themselves are not part of this record.

    - `claude_artifact_id: string`

      Tagged ID of the artifact the connector was shared on.

    - `mcp_server_id: string`

      Tagged ID of the member's connector (MCP server) that was shared.

    - `id: optional string`

      Unique identifier for the activity e.g. 'activity_abcd1234'

    - `created_at: optional string`

      When this activity occurred.

      format: date-time

    - `organization_id: optional string or null`

      Organization ID this activity is associated with

    - `organization_uuid: optional string or null`

      Organization UUID where the activity occurred. Null when the activity is not tied to an organization (for example, login and logout events or calls to the Compliance API).

  - `ClaudeArtifactConnectorShareRevoked object`

    A member's share of a connector (MCP server) on an artifact was revoked, so the artifact no longer runs that connector's calls with the member's access; the actor is whoever revoked it, or the system when the sharing member was found to have view access only. A share can also stop working, for a time or for good, with no such record: for example when the artifact is deleted (see claude_published_artifact_deleted), when the member removes the connector or their account is removed, when the sharing member has not opened the artifact for a long time, when the sharing member no longer has direct access to the artifact, or when an administrator turns Live sharing off.

    - `type: optional "claude_artifact_connector_share_revoked"`

      default: claude_artifact_connector_share_revoked

    - `actor: APIActor or UserActor or UnauthenticatedUserActor or 9 more`

      - `APIActor object`

        - `type: optional "api_actor"`

          default: api_actor

        - `api_key_id: string`

        - `ip_address: string`

        - `user_agent: string`

      - `UserActor object`

        - `type: optional "user_actor"`

          default: user_actor

        - `email_address: string`

          format: email

        - `ip_address: string`

        - `user_agent: string`

        - `user_id: string`

      - `UnauthenticatedUserActor object`

        - `type: optional "unauthenticated_user_actor"`

          default: unauthenticated_user_actor

        - `ip_address: string`

        - `user_agent: string`

        - `unauthenticated_email_address: optional string or null`

          format: email

      - `AnthropicActor object`

        - `type: optional "anthropic_actor"`

          default: anthropic_actor

        - `email_address: optional string or null`

          format: email

      - `SystemActor object`

        Automated background processing performed by Anthropic systems, acting
        without a user or customer credential.

        - `type: optional "system_actor"`

          default: system_actor

        - `service: optional string or null`

          Name of the automated process that performed the action, when known.

      - `AgentActor object`

        An agent acting under its own identity rather than a user's.

        - `type: optional "agent_actor"`

          default: agent_actor

        - `agent_id: string`

          The agent's ID, such as "cagt_01HX...".

      - `AdminAPIKeyActor object`

        - `type: optional "admin_api_key_actor"`

          default: admin_api_key_actor

        - `admin_api_key_id: string`

        - `ip_address: string`

        - `user_agent: string`

      - `ServiceAccountActor object`

        - `type: optional "service_account_actor"`

          default: service_account_actor

        - `ip_address: string`

        - `service_account_id: string`

        - `user_agent: string`

      - `ScimDirectorySyncActor object`

        - `type: optional "scim_directory_sync_actor"`

          default: scim_directory_sync_actor

        - `directory_id: string`

        - `workos_event_id: string`

        - `idp_connection_type: optional string or null`

      - `FederatedIdentityActor object`

        A federated external workload authenticated via a verified OIDC token.

        Carries the verified issuer, subject, and audience claims from the
        presented JWT.

        - `type: optional "federated_identity_actor"`

          default: federated_identity_actor

        - `issuer: string`

        - `subject: string`

        - `audience: optional array of string`

        - `ip_address: optional string or null`

        - `user_agent: optional string or null`

      - `FederatedActor object`

        An external identity asserted by a trusted provider — a cloud-provider
        gateway or a customer-registered federation issuer — acting without an
        Anthropic-provisioned account or service account.

        - `type: optional "federated_actor"`

          default: federated_actor

        - `provider: Aws or Azure or Gcp or Oidc`

          - `Aws object`

            Asserting party: the AWS account the organization is bound to.

            - `type: optional "aws"`

              default: aws

            - `account_id: string`

            - `signed_principal: string`

              The AWS-signed ARN of the IAM principal that requested the token.

          - `Azure object`

            Asserting party: the Azure subscription the organization is bound to.

            - `type: optional "azure"`

              default: azure

            - `subscription_id: string`

          - `Gcp object`

            Asserting party: the GCP project the organization is bound to.

            - `type: optional "gcp"`

              default: gcp

            - `project_number: string`

          - `Oidc object`

            Asserting party: a customer-registered OIDC federation issuer.

            - `type: optional "oidc"`

              default: oidc

            - `issuer: optional string or null`

              The federation issuer's URL. Null when the presented credential failed verification.

        - `ip_address: optional string or null`

        - `subject: optional string or null`

          The provider's verified identifier for the caller; its form depends on the provider.

        - `user_agent: optional string or null`

      - `AttestedDeviceActor object`

        An attested mobile device authenticated via Apple App Attest.

        - `type: optional "attested_device_actor"`

          default: attested_device_actor

        - `external_client_id: string`

        - `kid_hash: string`

        - `ip_address: optional string or null`

        - `user_agent: optional string or null`

    - `claude_artifact_id: string`

      Tagged ID of the artifact the connector had been shared on.

    - `mcp_server_id: string`

      Tagged ID of the connector (MCP server) whose share was revoked.

    - `reason: "replaced" or "sharer_lost_edit_access" or "unspecified" or "withdrawn"`

      Why the share was revoked: `withdrawn` (someone who could edit the artifact, or the sharing member, withdrew it), `replaced` (a newer share of a connector of the same name on this artifact took its place, from another member or from the same member after connecting the connector again) or `sharer_lost_edit_access` (the sharing member could still view the artifact but no longer edit it; recorded when the artifact is next opened, which can be later than the change). Values may be added over time; treat an unrecognized value as `withdrawn`. `unspecified` is never emitted.

      - `"replaced"`

      - `"sharer_lost_edit_access"`

      - `"unspecified"`

      - `"withdrawn"`

    - `shared_by_user_id: string`

      Tagged ID of the member whose share it was; the actor is who or what revoked it.

    - `id: optional string`

      Unique identifier for the activity e.g. 'activity_abcd1234'

    - `created_at: optional string`

      When this activity occurred.

      format: date-time

    - `organization_id: optional string or null`

      Organization ID this activity is associated with

    - `organization_uuid: optional string or null`

      Organization UUID where the activity occurred. Null when the activity is not tied to an organization (for example, login and logout events or calls to the Compliance API).

  - `ClaudeArtifactDuplicated object`

    A user duplicated an artifact they could view into a new artifact that they own. The actor is the user who created the copy; the source artifact is not modified.

    - `type: optional "claude_artifact_duplicated"`

      default: claude_artifact_duplicated

    - `actor: APIActor or UserActor or UnauthenticatedUserActor or 9 more`

      - `APIActor object`

        - `type: optional "api_actor"`

          default: api_actor

        - `api_key_id: string`

        - `ip_address: string`

        - `user_agent: string`

      - `UserActor object`

        - `type: optional "user_actor"`

          default: user_actor

        - `email_address: string`

          format: email

        - `ip_address: string`

        - `user_agent: string`

        - `user_id: string`

      - `UnauthenticatedUserActor object`

        - `type: optional "unauthenticated_user_actor"`

          default: unauthenticated_user_actor

        - `ip_address: string`

        - `user_agent: string`

        - `unauthenticated_email_address: optional string or null`

          format: email

      - `AnthropicActor object`

        - `type: optional "anthropic_actor"`

          default: anthropic_actor

        - `email_address: optional string or null`

          format: email

      - `SystemActor object`

        Automated background processing performed by Anthropic systems, acting
        without a user or customer credential.

        - `type: optional "system_actor"`

          default: system_actor

        - `service: optional string or null`

          Name of the automated process that performed the action, when known.

      - `AgentActor object`

        An agent acting under its own identity rather than a user's.

        - `type: optional "agent_actor"`

          default: agent_actor

        - `agent_id: string`

          The agent's ID, such as "cagt_01HX...".

      - `AdminAPIKeyActor object`

        - `type: optional "admin_api_key_actor"`

          default: admin_api_key_actor

        - `admin_api_key_id: string`

        - `ip_address: string`

        - `user_agent: string`

      - `ServiceAccountActor object`

        - `type: optional "service_account_actor"`

          default: service_account_actor

        - `ip_address: string`

        - `service_account_id: string`

        - `user_agent: string`

      - `ScimDirectorySyncActor object`

        - `type: optional "scim_directory_sync_actor"`

          default: scim_directory_sync_actor

        - `directory_id: string`

        - `workos_event_id: string`

        - `idp_connection_type: optional string or null`

      - `FederatedIdentityActor object`

        A federated external workload authenticated via a verified OIDC token.

        Carries the verified issuer, subject, and audience claims from the
        presented JWT.

        - `type: optional "federated_identity_actor"`

          default: federated_identity_actor

        - `issuer: string`

        - `subject: string`

        - `audience: optional array of string`

        - `ip_address: optional string or null`

        - `user_agent: optional string or null`

      - `FederatedActor object`

        An external identity asserted by a trusted provider — a cloud-provider
        gateway or a customer-registered federation issuer — acting without an
        Anthropic-provisioned account or service account.

        - `type: optional "federated_actor"`

          default: federated_actor

        - `provider: Aws or Azure or Gcp or Oidc`

          - `Aws object`

            Asserting party: the AWS account the organization is bound to.

            - `type: optional "aws"`

              default: aws

            - `account_id: string`

            - `signed_principal: string`

              The AWS-signed ARN of the IAM principal that requested the token.

          - `Azure object`

            Asserting party: the Azure subscription the organization is bound to.

            - `type: optional "azure"`

              default: azure

            - `subscription_id: string`

          - `Gcp object`

            Asserting party: the GCP project the organization is bound to.

            - `type: optional "gcp"`

              default: gcp

            - `project_number: string`

          - `Oidc object`

            Asserting party: a customer-registered OIDC federation issuer.

            - `type: optional "oidc"`

              default: oidc

            - `issuer: optional string or null`

              The federation issuer's URL. Null when the presented credential failed verification.

        - `ip_address: optional string or null`

        - `subject: optional string or null`

          The provider's verified identifier for the caller; its form depends on the provider.

        - `user_agent: optional string or null`

      - `AttestedDeviceActor object`

        An attested mobile device authenticated via Apple App Attest.

        - `type: optional "attested_device_actor"`

          default: attested_device_actor

        - `external_client_id: string`

        - `kid_hash: string`

        - `ip_address: optional string or null`

        - `user_agent: optional string or null`

    - `claude_artifact_id: string`

      Tagged ID of the new artifact created by the duplication. It is owned by the actor and is independent of the source artifact.

    - `source_claude_artifact_id: string`

      Tagged ID of the artifact that was copied.

    - `id: optional string`

      Unique identifier for the activity e.g. 'activity_abcd1234'

    - `created_at: optional string`

      When this activity occurred.

      format: date-time

    - `organization_id: optional string or null`

      Organization ID this activity is associated with

    - `organization_uuid: optional string or null`

      Organization UUID where the activity occurred. Null when the activity is not tied to an organization (for example, login and logout events or calls to the Compliance API).

    - `source_claude_artifact_version_id: optional string or null`

      The version of the source artifact that was copied into the new artifact.

  - `ClaudeArtifactExported object`

    A person exported a Claude Docs document from its page on claude.ai, saved a file from an artifact's page, or sent a Claude Docs, Sheets or Slides file to Google Drive, or Claude or an artifact's code exported a document through the Claude Docs connector; one export can record more than one activity, and some exports by an artifact's code are not recorded.

    - `type: optional "claude_artifact_exported"`

      default: claude_artifact_exported

    - `actor: APIActor or UserActor or UnauthenticatedUserActor or 9 more`

      - `APIActor object`

        - `type: optional "api_actor"`

          default: api_actor

        - `api_key_id: string`

        - `ip_address: string`

        - `user_agent: string`

      - `UserActor object`

        - `type: optional "user_actor"`

          default: user_actor

        - `email_address: string`

          format: email

        - `ip_address: string`

        - `user_agent: string`

        - `user_id: string`

      - `UnauthenticatedUserActor object`

        - `type: optional "unauthenticated_user_actor"`

          default: unauthenticated_user_actor

        - `ip_address: string`

        - `user_agent: string`

        - `unauthenticated_email_address: optional string or null`

          format: email

      - `AnthropicActor object`

        - `type: optional "anthropic_actor"`

          default: anthropic_actor

        - `email_address: optional string or null`

          format: email

      - `SystemActor object`

        Automated background processing performed by Anthropic systems, acting
        without a user or customer credential.

        - `type: optional "system_actor"`

          default: system_actor

        - `service: optional string or null`

          Name of the automated process that performed the action, when known.

      - `AgentActor object`

        An agent acting under its own identity rather than a user's.

        - `type: optional "agent_actor"`

          default: agent_actor

        - `agent_id: string`

          The agent's ID, such as "cagt_01HX...".

      - `AdminAPIKeyActor object`

        - `type: optional "admin_api_key_actor"`

          default: admin_api_key_actor

        - `admin_api_key_id: string`

        - `ip_address: string`

        - `user_agent: string`

      - `ServiceAccountActor object`

        - `type: optional "service_account_actor"`

          default: service_account_actor

        - `ip_address: string`

        - `service_account_id: string`

        - `user_agent: string`

      - `ScimDirectorySyncActor object`

        - `type: optional "scim_directory_sync_actor"`

          default: scim_directory_sync_actor

        - `directory_id: string`

        - `workos_event_id: string`

        - `idp_connection_type: optional string or null`

      - `FederatedIdentityActor object`

        A federated external workload authenticated via a verified OIDC token.

        Carries the verified issuer, subject, and audience claims from the
        presented JWT.

        - `type: optional "federated_identity_actor"`

          default: federated_identity_actor

        - `issuer: string`

        - `subject: string`

        - `audience: optional array of string`

        - `ip_address: optional string or null`

        - `user_agent: optional string or null`

      - `FederatedActor object`

        An external identity asserted by a trusted provider — a cloud-provider
        gateway or a customer-registered federation issuer — acting without an
        Anthropic-provisioned account or service account.

        - `type: optional "federated_actor"`

          default: federated_actor

        - `provider: Aws or Azure or Gcp or Oidc`

          - `Aws object`

            Asserting party: the AWS account the organization is bound to.

            - `type: optional "aws"`

              default: aws

            - `account_id: string`

            - `signed_principal: string`

              The AWS-signed ARN of the IAM principal that requested the token.

          - `Azure object`

            Asserting party: the Azure subscription the organization is bound to.

            - `type: optional "azure"`

              default: azure

            - `subscription_id: string`

          - `Gcp object`

            Asserting party: the GCP project the organization is bound to.

            - `type: optional "gcp"`

              default: gcp

            - `project_number: string`

          - `Oidc object`

            Asserting party: a customer-registered OIDC federation issuer.

            - `type: optional "oidc"`

              default: oidc

            - `issuer: optional string or null`

              The federation issuer's URL. Null when the presented credential failed verification.

        - `ip_address: optional string or null`

        - `subject: optional string or null`

          The provider's verified identifier for the caller; its form depends on the provider.

        - `user_agent: optional string or null`

      - `AttestedDeviceActor object`

        An attested mobile device authenticated via Apple App Attest.

        - `type: optional "attested_device_actor"`

          default: attested_device_actor

        - `external_client_id: string`

        - `kid_hash: string`

        - `ip_address: optional string or null`

        - `user_agent: optional string or null`

    - `claude_artifact_id: string`

      Tagged ID of the artifact. The title, the file name and the contents are not recorded.

    - `export_format: "csv" or "docx" or "html" or 9 more`

      The format of the export. "unspecified" is any other format. Values may be added over time.

      - `"csv"`

      - `"docx"`

      - `"html"`

      - `"image"`

      - `"markdown"`

      - `"pdf"`

      - `"pptx"`

      - `"text"`

      - `"unspecified"`

      - `"video"`

      - `"xlsx"`

      - `"zip"`

    - `id: optional string`

      Unique identifier for the activity e.g. 'activity_abcd1234'

    - `acted_through: optional "claude_tool" or "unspecified" or null`

      The value is `claude_tool` if Claude made the export. In that case, `actor` identifies the person Claude acted for or the agent Claude acted as. The value is null if the export came from an artifact's page or code. This field is always present. Values may be added over time.

      - `"claude_tool"`

      - `"unspecified"`

    - `actor_outside_organization: optional boolean or null`

      True when the person, such as someone invited to the artifact by email, belongs to a different organization than the artifact owner's organization, where this activity is recorded. Always present.

    - `created_at: optional string`

      When this activity occurred.

      format: date-time

    - `export_destination: optional "device" or "google_drive" or "notion" or "unspecified" or null`

      Where the export went. "unspecified" is a Claude Docs document that was served as a file or as Markdown to copy, which may never have been saved. Always present. Values may be added over time.

      - `"device"`

      - `"google_drive"`

      - `"notion"`

      - `"unspecified"`

    - `organization_id: optional string or null`

      Organization ID this activity is associated with

    - `organization_uuid: optional string or null`

      Organization UUID where the activity occurred. Null when the activity is not tied to an organization (for example, login and logout events or calls to the Compliance API).

    - `size_bytes: optional number or null`

      The size of the exported file in bytes, or null when it is not known.

  - `ClaudeArtifactExternalSharingPermissionUpdated object`

    An organization admin allowed one artifact to be shared outside the organization by link while the organization-wide external sharing setting was off, or revoked that permission.

    - `type: optional "claude_artifact_external_sharing_permission_updated"`

      default: claude_artifact_external_sharing_permission_updated

    - `action: "allowed" or "revoked" or "unspecified"`

      Whether the permission was allowed or revoked.

      - `"allowed"`

      - `"revoked"`

      - `"unspecified"`

    - `actor: APIActor or UserActor or UnauthenticatedUserActor or 9 more`

      - `APIActor object`

        - `type: optional "api_actor"`

          default: api_actor

        - `api_key_id: string`

        - `ip_address: string`

        - `user_agent: string`

      - `UserActor object`

        - `type: optional "user_actor"`

          default: user_actor

        - `email_address: string`

          format: email

        - `ip_address: string`

        - `user_agent: string`

        - `user_id: string`

      - `UnauthenticatedUserActor object`

        - `type: optional "unauthenticated_user_actor"`

          default: unauthenticated_user_actor

        - `ip_address: string`

        - `user_agent: string`

        - `unauthenticated_email_address: optional string or null`

          format: email

      - `AnthropicActor object`

        - `type: optional "anthropic_actor"`

          default: anthropic_actor

        - `email_address: optional string or null`

          format: email

      - `SystemActor object`

        Automated background processing performed by Anthropic systems, acting
        without a user or customer credential.

        - `type: optional "system_actor"`

          default: system_actor

        - `service: optional string or null`

          Name of the automated process that performed the action, when known.

      - `AgentActor object`

        An agent acting under its own identity rather than a user's.

        - `type: optional "agent_actor"`

          default: agent_actor

        - `agent_id: string`

          The agent's ID, such as "cagt_01HX...".

      - `AdminAPIKeyActor object`

        - `type: optional "admin_api_key_actor"`

          default: admin_api_key_actor

        - `admin_api_key_id: string`

        - `ip_address: string`

        - `user_agent: string`

      - `ServiceAccountActor object`

        - `type: optional "service_account_actor"`

          default: service_account_actor

        - `ip_address: string`

        - `service_account_id: string`

        - `user_agent: string`

      - `ScimDirectorySyncActor object`

        - `type: optional "scim_directory_sync_actor"`

          default: scim_directory_sync_actor

        - `directory_id: string`

        - `workos_event_id: string`

        - `idp_connection_type: optional string or null`

      - `FederatedIdentityActor object`

        A federated external workload authenticated via a verified OIDC token.

        Carries the verified issuer, subject, and audience claims from the
        presented JWT.

        - `type: optional "federated_identity_actor"`

          default: federated_identity_actor

        - `issuer: string`

        - `subject: string`

        - `audience: optional array of string`

        - `ip_address: optional string or null`

        - `user_agent: optional string or null`

      - `FederatedActor object`

        An external identity asserted by a trusted provider — a cloud-provider
        gateway or a customer-registered federation issuer — acting without an
        Anthropic-provisioned account or service account.

        - `type: optional "federated_actor"`

          default: federated_actor

        - `provider: Aws or Azure or Gcp or Oidc`

          - `Aws object`

            Asserting party: the AWS account the organization is bound to.

            - `type: optional "aws"`

              default: aws

            - `account_id: string`

            - `signed_principal: string`

              The AWS-signed ARN of the IAM principal that requested the token.

          - `Azure object`

            Asserting party: the Azure subscription the organization is bound to.

            - `type: optional "azure"`

              default: azure

            - `subscription_id: string`

          - `Gcp object`

            Asserting party: the GCP project the organization is bound to.

            - `type: optional "gcp"`

              default: gcp

            - `project_number: string`

          - `Oidc object`

            Asserting party: a customer-registered OIDC federation issuer.

            - `type: optional "oidc"`

              default: oidc

            - `issuer: optional string or null`

              The federation issuer's URL. Null when the presented credential failed verification.

        - `ip_address: optional string or null`

        - `subject: optional string or null`

          The provider's verified identifier for the caller; its form depends on the provider.

        - `user_agent: optional string or null`

      - `AttestedDeviceActor object`

        An attested mobile device authenticated via Apple App Attest.

        - `type: optional "attested_device_actor"`

          default: attested_device_actor

        - `external_client_id: string`

        - `kid_hash: string`

        - `ip_address: optional string or null`

        - `user_agent: optional string or null`

    - `claude_artifact_id: string`

      Tagged ID of the artifact.

    - `id: optional string`

      Unique identifier for the activity e.g. 'activity_abcd1234'

    - `created_at: optional string`

      When this activity occurred.

      format: date-time

    - `organization_id: optional string or null`

      Organization ID this activity is associated with

    - `organization_uuid: optional string or null`

      Organization UUID where the activity occurred. Null when the activity is not tied to an organization (for example, login and logout events or calls to the Compliance API).

  - `ClaudeArtifactFolderCreated object`

    A folder for artifacts was created, inside another folder or in none.

    - `type: optional "claude_artifact_folder_created"`

      default: claude_artifact_folder_created

    - `actor: APIActor or UserActor or UnauthenticatedUserActor or 9 more`

      - `APIActor object`

        - `type: optional "api_actor"`

          default: api_actor

        - `api_key_id: string`

        - `ip_address: string`

        - `user_agent: string`

      - `UserActor object`

        - `type: optional "user_actor"`

          default: user_actor

        - `email_address: string`

          format: email

        - `ip_address: string`

        - `user_agent: string`

        - `user_id: string`

      - `UnauthenticatedUserActor object`

        - `type: optional "unauthenticated_user_actor"`

          default: unauthenticated_user_actor

        - `ip_address: string`

        - `user_agent: string`

        - `unauthenticated_email_address: optional string or null`

          format: email

      - `AnthropicActor object`

        - `type: optional "anthropic_actor"`

          default: anthropic_actor

        - `email_address: optional string or null`

          format: email

      - `SystemActor object`

        Automated background processing performed by Anthropic systems, acting
        without a user or customer credential.

        - `type: optional "system_actor"`

          default: system_actor

        - `service: optional string or null`

          Name of the automated process that performed the action, when known.

      - `AgentActor object`

        An agent acting under its own identity rather than a user's.

        - `type: optional "agent_actor"`

          default: agent_actor

        - `agent_id: string`

          The agent's ID, such as "cagt_01HX...".

      - `AdminAPIKeyActor object`

        - `type: optional "admin_api_key_actor"`

          default: admin_api_key_actor

        - `admin_api_key_id: string`

        - `ip_address: string`

        - `user_agent: string`

      - `ServiceAccountActor object`

        - `type: optional "service_account_actor"`

          default: service_account_actor

        - `ip_address: string`

        - `service_account_id: string`

        - `user_agent: string`

      - `ScimDirectorySyncActor object`

        - `type: optional "scim_directory_sync_actor"`

          default: scim_directory_sync_actor

        - `directory_id: string`

        - `workos_event_id: string`

        - `idp_connection_type: optional string or null`

      - `FederatedIdentityActor object`

        A federated external workload authenticated via a verified OIDC token.

        Carries the verified issuer, subject, and audience claims from the
        presented JWT.

        - `type: optional "federated_identity_actor"`

          default: federated_identity_actor

        - `issuer: string`

        - `subject: string`

        - `audience: optional array of string`

        - `ip_address: optional string or null`

        - `user_agent: optional string or null`

      - `FederatedActor object`

        An external identity asserted by a trusted provider — a cloud-provider
        gateway or a customer-registered federation issuer — acting without an
        Anthropic-provisioned account or service account.

        - `type: optional "federated_actor"`

          default: federated_actor

        - `provider: Aws or Azure or Gcp or Oidc`

          - `Aws object`

            Asserting party: the AWS account the organization is bound to.

            - `type: optional "aws"`

              default: aws

            - `account_id: string`

            - `signed_principal: string`

              The AWS-signed ARN of the IAM principal that requested the token.

          - `Azure object`

            Asserting party: the Azure subscription the organization is bound to.

            - `type: optional "azure"`

              default: azure

            - `subscription_id: string`

          - `Gcp object`

            Asserting party: the GCP project the organization is bound to.

            - `type: optional "gcp"`

              default: gcp

            - `project_number: string`

          - `Oidc object`

            Asserting party: a customer-registered OIDC federation issuer.

            - `type: optional "oidc"`

              default: oidc

            - `issuer: optional string or null`

              The federation issuer's URL. Null when the presented credential failed verification.

        - `ip_address: optional string or null`

        - `subject: optional string or null`

          The provider's verified identifier for the caller; its form depends on the provider.

        - `user_agent: optional string or null`

      - `AttestedDeviceActor object`

        An attested mobile device authenticated via Apple App Attest.

        - `type: optional "attested_device_actor"`

          default: attested_device_actor

        - `external_client_id: string`

        - `kid_hash: string`

        - `ip_address: optional string or null`

        - `user_agent: optional string or null`

    - `claude_artifact_folder_id: string`

      Tagged ID ("cfld_...") of the folder that was created.

    - `id: optional string`

      Unique identifier for the activity e.g. 'activity_abcd1234'

    - `created_at: optional string`

      When this activity occurred.

      format: date-time

    - `organization_id: optional string or null`

      Organization ID this activity is associated with

    - `organization_uuid: optional string or null`

      Organization UUID where the activity occurred. Null when the activity is not tied to an organization (for example, login and logout events or calls to the Compliance API).

    - `parent_claude_artifact_folder_id: optional string or null`

      Tagged ID ("cfld_...") of the folder that the new folder was created directly inside; absent when it was created in no other folder.

  - `ClaudeArtifactFolderMoved object`

    A folder for artifacts was moved into, out of or between other folders, by its owner or by someone else, whether or not a folder is shared; the artifacts and folders inside it moved with it and were not recorded as moves of their own.

    - `type: optional "claude_artifact_folder_moved"`

      default: claude_artifact_folder_moved

    - `actor: APIActor or UserActor or UnauthenticatedUserActor or 9 more`

      - `APIActor object`

        - `type: optional "api_actor"`

          default: api_actor

        - `api_key_id: string`

        - `ip_address: string`

        - `user_agent: string`

      - `UserActor object`

        - `type: optional "user_actor"`

          default: user_actor

        - `email_address: string`

          format: email

        - `ip_address: string`

        - `user_agent: string`

        - `user_id: string`

      - `UnauthenticatedUserActor object`

        - `type: optional "unauthenticated_user_actor"`

          default: unauthenticated_user_actor

        - `ip_address: string`

        - `user_agent: string`

        - `unauthenticated_email_address: optional string or null`

          format: email

      - `AnthropicActor object`

        - `type: optional "anthropic_actor"`

          default: anthropic_actor

        - `email_address: optional string or null`

          format: email

      - `SystemActor object`

        Automated background processing performed by Anthropic systems, acting
        without a user or customer credential.

        - `type: optional "system_actor"`

          default: system_actor

        - `service: optional string or null`

          Name of the automated process that performed the action, when known.

      - `AgentActor object`

        An agent acting under its own identity rather than a user's.

        - `type: optional "agent_actor"`

          default: agent_actor

        - `agent_id: string`

          The agent's ID, such as "cagt_01HX...".

      - `AdminAPIKeyActor object`

        - `type: optional "admin_api_key_actor"`

          default: admin_api_key_actor

        - `admin_api_key_id: string`

        - `ip_address: string`

        - `user_agent: string`

      - `ServiceAccountActor object`

        - `type: optional "service_account_actor"`

          default: service_account_actor

        - `ip_address: string`

        - `service_account_id: string`

        - `user_agent: string`

      - `ScimDirectorySyncActor object`

        - `type: optional "scim_directory_sync_actor"`

          default: scim_directory_sync_actor

        - `directory_id: string`

        - `workos_event_id: string`

        - `idp_connection_type: optional string or null`

      - `FederatedIdentityActor object`

        A federated external workload authenticated via a verified OIDC token.

        Carries the verified issuer, subject, and audience claims from the
        presented JWT.

        - `type: optional "federated_identity_actor"`

          default: federated_identity_actor

        - `issuer: string`

        - `subject: string`

        - `audience: optional array of string`

        - `ip_address: optional string or null`

        - `user_agent: optional string or null`

      - `FederatedActor object`

        An external identity asserted by a trusted provider — a cloud-provider
        gateway or a customer-registered federation issuer — acting without an
        Anthropic-provisioned account or service account.

        - `type: optional "federated_actor"`

          default: federated_actor

        - `provider: Aws or Azure or Gcp or Oidc`

          - `Aws object`

            Asserting party: the AWS account the organization is bound to.

            - `type: optional "aws"`

              default: aws

            - `account_id: string`

            - `signed_principal: string`

              The AWS-signed ARN of the IAM principal that requested the token.

          - `Azure object`

            Asserting party: the Azure subscription the organization is bound to.

            - `type: optional "azure"`

              default: azure

            - `subscription_id: string`

          - `Gcp object`

            Asserting party: the GCP project the organization is bound to.

            - `type: optional "gcp"`

              default: gcp

            - `project_number: string`

          - `Oidc object`

            Asserting party: a customer-registered OIDC federation issuer.

            - `type: optional "oidc"`

              default: oidc

            - `issuer: optional string or null`

              The federation issuer's URL. Null when the presented credential failed verification.

        - `ip_address: optional string or null`

        - `subject: optional string or null`

          The provider's verified identifier for the caller; its form depends on the provider.

        - `user_agent: optional string or null`

      - `AttestedDeviceActor object`

        An attested mobile device authenticated via Apple App Attest.

        - `type: optional "attested_device_actor"`

          default: attested_device_actor

        - `external_client_id: string`

        - `kid_hash: string`

        - `ip_address: optional string or null`

        - `user_agent: optional string or null`

    - `claude_artifact_folder_id: string`

      Tagged ID ("cfld_...") of the folder that was moved.

    - `id: optional string`

      Unique identifier for the activity e.g. 'activity_abcd1234'

    - `created_at: optional string`

      When this activity occurred.

      format: date-time

    - `member_gained_count: optional number or null`

      The number of people with whom a folder containing the moved folder, directly or through other folders, was individually shared after the move and none was before; people who gained access only another way, such as through a group or organization-wide sharing, are not counted, so zero does not mean that nobody gained access, and those counted can already have had access another way, for example through the moved folder's own sharing; absent when it could not be determined.

    - `member_lost_count: optional number or null`

      The number of people with whom a folder containing the moved folder, directly or through other folders, was individually shared before the move and none was after; people who had access only another way, such as through a group or organization-wide sharing, are not counted, so zero does not mean that nobody lost access, and those counted can still have access another way, for example through the moved folder's own sharing; absent when it could not be determined.

    - `member_lowered_count: optional number or null`

      The number of people with whom a folder containing the moved folder, directly or through other folders, was individually shared both before and after the move, at a lower access level after than before; a person's level is the highest that any of those folders gave them, and the moved folder's own sharing is not compared; absent when it could not be determined.

    - `member_raised_count: optional number or null`

      The number of people with whom a folder containing the moved folder, directly or through other folders, was individually shared both before and after the move, at a higher access level after than before; a person's level is the highest that any of those folders gave them, and the moved folder's own sharing is not compared; absent when it could not be determined.

    - `moved_by_owner: optional boolean or null`

      True when the person who moved the folder was its owner, false when it was someone else.

    - `organization_id: optional string or null`

      Organization ID this activity is associated with

    - `organization_sharing_change: optional "gained" or "lost" or "lowered" or 3 more or null`

      How the move changed the sharing with the whole organization of the folders containing the moved folder, directly or through other folders, by the highest access level that any of them gave the whole organization before and after the move: `gained` when none gave any before and one did after, `lost` when one did before and none did after, `raised` or `lowered` when that level was higher or lower after the move, `unchanged` when it was the same or none gave any; this follows the sharing saved on those folders, which can differ from who can open them, for example while sharing with the whole organization is turned off; the moved folder's own sharing is not compared; absent when it could not be determined.

      - `"gained"`

      - `"lost"`

      - `"lowered"`

      - `"raised"`

      - `"unchanged"`

      - `"unspecified"`

    - `organization_uuid: optional string or null`

      Organization UUID where the activity occurred. Null when the activity is not tied to an organization (for example, login and logout events or calls to the Compliance API).

    - `parent_claude_artifact_folder_id: optional string or null`

      Tagged ID ("cfld_...") of the folder that directly contained the moved folder after the move; absent when the moved folder was left in no other folder.

    - `previous_parent_claude_artifact_folder_id: optional string or null`

      Tagged ID ("cfld_...") of the folder that directly contained the moved folder before the move; absent when the moved folder was in no other folder, or when that could not be determined.

  - `ClaudeArtifactInviteAccepted object`

    Someone outside the organization signed in with a verified account and accepted an invitation to an artifact, and can now open it; recorded in the artifact owner's organization. The person who accepted is identified by `invitee_user_id`.

    - `type: optional "claude_artifact_invite_accepted"`

      default: claude_artifact_invite_accepted

    - `actor: APIActor or UserActor or UnauthenticatedUserActor or 9 more`

      - `APIActor object`

        - `type: optional "api_actor"`

          default: api_actor

        - `api_key_id: string`

        - `ip_address: string`

        - `user_agent: string`

      - `UserActor object`

        - `type: optional "user_actor"`

          default: user_actor

        - `email_address: string`

          format: email

        - `ip_address: string`

        - `user_agent: string`

        - `user_id: string`

      - `UnauthenticatedUserActor object`

        - `type: optional "unauthenticated_user_actor"`

          default: unauthenticated_user_actor

        - `ip_address: string`

        - `user_agent: string`

        - `unauthenticated_email_address: optional string or null`

          format: email

      - `AnthropicActor object`

        - `type: optional "anthropic_actor"`

          default: anthropic_actor

        - `email_address: optional string or null`

          format: email

      - `SystemActor object`

        Automated background processing performed by Anthropic systems, acting
        without a user or customer credential.

        - `type: optional "system_actor"`

          default: system_actor

        - `service: optional string or null`

          Name of the automated process that performed the action, when known.

      - `AgentActor object`

        An agent acting under its own identity rather than a user's.

        - `type: optional "agent_actor"`

          default: agent_actor

        - `agent_id: string`

          The agent's ID, such as "cagt_01HX...".

      - `AdminAPIKeyActor object`

        - `type: optional "admin_api_key_actor"`

          default: admin_api_key_actor

        - `admin_api_key_id: string`

        - `ip_address: string`

        - `user_agent: string`

      - `ServiceAccountActor object`

        - `type: optional "service_account_actor"`

          default: service_account_actor

        - `ip_address: string`

        - `service_account_id: string`

        - `user_agent: string`

      - `ScimDirectorySyncActor object`

        - `type: optional "scim_directory_sync_actor"`

          default: scim_directory_sync_actor

        - `directory_id: string`

        - `workos_event_id: string`

        - `idp_connection_type: optional string or null`

      - `FederatedIdentityActor object`

        A federated external workload authenticated via a verified OIDC token.

        Carries the verified issuer, subject, and audience claims from the
        presented JWT.

        - `type: optional "federated_identity_actor"`

          default: federated_identity_actor

        - `issuer: string`

        - `subject: string`

        - `audience: optional array of string`

        - `ip_address: optional string or null`

        - `user_agent: optional string or null`

      - `FederatedActor object`

        An external identity asserted by a trusted provider — a cloud-provider
        gateway or a customer-registered federation issuer — acting without an
        Anthropic-provisioned account or service account.

        - `type: optional "federated_actor"`

          default: federated_actor

        - `provider: Aws or Azure or Gcp or Oidc`

          - `Aws object`

            Asserting party: the AWS account the organization is bound to.

            - `type: optional "aws"`

              default: aws

            - `account_id: string`

            - `signed_principal: string`

              The AWS-signed ARN of the IAM principal that requested the token.

          - `Azure object`

            Asserting party: the Azure subscription the organization is bound to.

            - `type: optional "azure"`

              default: azure

            - `subscription_id: string`

          - `Gcp object`

            Asserting party: the GCP project the organization is bound to.

            - `type: optional "gcp"`

              default: gcp

            - `project_number: string`

          - `Oidc object`

            Asserting party: a customer-registered OIDC federation issuer.

            - `type: optional "oidc"`

              default: oidc

            - `issuer: optional string or null`

              The federation issuer's URL. Null when the presented credential failed verification.

        - `ip_address: optional string or null`

        - `subject: optional string or null`

          The provider's verified identifier for the caller; its form depends on the provider.

        - `user_agent: optional string or null`

      - `AttestedDeviceActor object`

        An attested mobile device authenticated via Apple App Attest.

        - `type: optional "attested_device_actor"`

          default: attested_device_actor

        - `external_client_id: string`

        - `kid_hash: string`

        - `ip_address: optional string or null`

        - `user_agent: optional string or null`

    - `claude_artifact_id: string`

      Tagged ID of the artifact the invitation is for.

    - `claude_artifact_invite_id: string`

      Tagged ID of the invitation that was accepted.

    - `invitee_email: string`

      Email address the invitation was sent to. If it was accepted with an account that has a different address, this is a placeholder ending in `@accepted-by-link.invalid`, and the created activity with the same invitation ID has the address.

    - `invitee_user_id: string`

      Tagged user ID of the account outside the organization that accepted the invitation.

    - `role: string`

      The access level the invitation grants, for example `reader`.

    - `id: optional string`

      Unique identifier for the activity e.g. 'activity_abcd1234'

    - `created_at: optional string`

      When this activity occurred.

      format: date-time

    - `organization_id: optional string or null`

      Organization ID this activity is associated with

    - `organization_uuid: optional string or null`

      Organization UUID where the activity occurred. Null when the activity is not tied to an organization (for example, login and logout events or calls to the Compliance API).

  - `ClaudeArtifactInviteCreated object`

    A member invited (or re-invited) an email address outside the organization to an artifact; recorded in the artifact owner's organization with the inviting member as the actor.

    - `type: optional "claude_artifact_invite_created"`

      default: claude_artifact_invite_created

    - `actor: APIActor or UserActor or UnauthenticatedUserActor or 9 more`

      - `APIActor object`

        - `type: optional "api_actor"`

          default: api_actor

        - `api_key_id: string`

        - `ip_address: string`

        - `user_agent: string`

      - `UserActor object`

        - `type: optional "user_actor"`

          default: user_actor

        - `email_address: string`

          format: email

        - `ip_address: string`

        - `user_agent: string`

        - `user_id: string`

      - `UnauthenticatedUserActor object`

        - `type: optional "unauthenticated_user_actor"`

          default: unauthenticated_user_actor

        - `ip_address: string`

        - `user_agent: string`

        - `unauthenticated_email_address: optional string or null`

          format: email

      - `AnthropicActor object`

        - `type: optional "anthropic_actor"`

          default: anthropic_actor

        - `email_address: optional string or null`

          format: email

      - `SystemActor object`

        Automated background processing performed by Anthropic systems, acting
        without a user or customer credential.

        - `type: optional "system_actor"`

          default: system_actor

        - `service: optional string or null`

          Name of the automated process that performed the action, when known.

      - `AgentActor object`

        An agent acting under its own identity rather than a user's.

        - `type: optional "agent_actor"`

          default: agent_actor

        - `agent_id: string`

          The agent's ID, such as "cagt_01HX...".

      - `AdminAPIKeyActor object`

        - `type: optional "admin_api_key_actor"`

          default: admin_api_key_actor

        - `admin_api_key_id: string`

        - `ip_address: string`

        - `user_agent: string`

      - `ServiceAccountActor object`

        - `type: optional "service_account_actor"`

          default: service_account_actor

        - `ip_address: string`

        - `service_account_id: string`

        - `user_agent: string`

      - `ScimDirectorySyncActor object`

        - `type: optional "scim_directory_sync_actor"`

          default: scim_directory_sync_actor

        - `directory_id: string`

        - `workos_event_id: string`

        - `idp_connection_type: optional string or null`

      - `FederatedIdentityActor object`

        A federated external workload authenticated via a verified OIDC token.

        Carries the verified issuer, subject, and audience claims from the
        presented JWT.

        - `type: optional "federated_identity_actor"`

          default: federated_identity_actor

        - `issuer: string`

        - `subject: string`

        - `audience: optional array of string`

        - `ip_address: optional string or null`

        - `user_agent: optional string or null`

      - `FederatedActor object`

        An external identity asserted by a trusted provider — a cloud-provider
        gateway or a customer-registered federation issuer — acting without an
        Anthropic-provisioned account or service account.

        - `type: optional "federated_actor"`

          default: federated_actor

        - `provider: Aws or Azure or Gcp or Oidc`

          - `Aws object`

            Asserting party: the AWS account the organization is bound to.

            - `type: optional "aws"`

              default: aws

            - `account_id: string`

            - `signed_principal: string`

              The AWS-signed ARN of the IAM principal that requested the token.

          - `Azure object`

            Asserting party: the Azure subscription the organization is bound to.

            - `type: optional "azure"`

              default: azure

            - `subscription_id: string`

          - `Gcp object`

            Asserting party: the GCP project the organization is bound to.

            - `type: optional "gcp"`

              default: gcp

            - `project_number: string`

          - `Oidc object`

            Asserting party: a customer-registered OIDC federation issuer.

            - `type: optional "oidc"`

              default: oidc

            - `issuer: optional string or null`

              The federation issuer's URL. Null when the presented credential failed verification.

        - `ip_address: optional string or null`

        - `subject: optional string or null`

          The provider's verified identifier for the caller; its form depends on the provider.

        - `user_agent: optional string or null`

      - `AttestedDeviceActor object`

        An attested mobile device authenticated via Apple App Attest.

        - `type: optional "attested_device_actor"`

          default: attested_device_actor

        - `external_client_id: string`

        - `kid_hash: string`

        - `ip_address: optional string or null`

        - `user_agent: optional string or null`

    - `claude_artifact_id: string`

      Tagged ID of the artifact the invitation is for.

    - `claude_artifact_invite_id: string`

      Tagged ID of the invitation; the same ID appears on the accepted, role-updated and revoked activities for this invitation, including a later re-invitation of the same address, unless it was accepted with an account that has a different address.

    - `invitee_email: string`

      Email address the invitation was sent to.

    - `role: string`

      The access level the invitation grants, for example `reader`.

    - `id: optional string`

      Unique identifier for the activity e.g. 'activity_abcd1234'

    - `created_at: optional string`

      When this activity occurred.

      format: date-time

    - `organization_id: optional string or null`

      Organization ID this activity is associated with

    - `organization_uuid: optional string or null`

      Organization UUID where the activity occurred. Null when the activity is not tied to an organization (for example, login and logout events or calls to the Compliance API).

  - `ClaudeArtifactInviteRevoked object`

    A member withdrew an invitation to an artifact for someone outside the organization, removing any access that invitation had granted; recorded in the artifact owner's organization with that member as the actor.

    - `type: optional "claude_artifact_invite_revoked"`

      default: claude_artifact_invite_revoked

    - `actor: APIActor or UserActor or UnauthenticatedUserActor or 9 more`

      - `APIActor object`

        - `type: optional "api_actor"`

          default: api_actor

        - `api_key_id: string`

        - `ip_address: string`

        - `user_agent: string`

      - `UserActor object`

        - `type: optional "user_actor"`

          default: user_actor

        - `email_address: string`

          format: email

        - `ip_address: string`

        - `user_agent: string`

        - `user_id: string`

      - `UnauthenticatedUserActor object`

        - `type: optional "unauthenticated_user_actor"`

          default: unauthenticated_user_actor

        - `ip_address: string`

        - `user_agent: string`

        - `unauthenticated_email_address: optional string or null`

          format: email

      - `AnthropicActor object`

        - `type: optional "anthropic_actor"`

          default: anthropic_actor

        - `email_address: optional string or null`

          format: email

      - `SystemActor object`

        Automated background processing performed by Anthropic systems, acting
        without a user or customer credential.

        - `type: optional "system_actor"`

          default: system_actor

        - `service: optional string or null`

          Name of the automated process that performed the action, when known.

      - `AgentActor object`

        An agent acting under its own identity rather than a user's.

        - `type: optional "agent_actor"`

          default: agent_actor

        - `agent_id: string`

          The agent's ID, such as "cagt_01HX...".

      - `AdminAPIKeyActor object`

        - `type: optional "admin_api_key_actor"`

          default: admin_api_key_actor

        - `admin_api_key_id: string`

        - `ip_address: string`

        - `user_agent: string`

      - `ServiceAccountActor object`

        - `type: optional "service_account_actor"`

          default: service_account_actor

        - `ip_address: string`

        - `service_account_id: string`

        - `user_agent: string`

      - `ScimDirectorySyncActor object`

        - `type: optional "scim_directory_sync_actor"`

          default: scim_directory_sync_actor

        - `directory_id: string`

        - `workos_event_id: string`

        - `idp_connection_type: optional string or null`

      - `FederatedIdentityActor object`

        A federated external workload authenticated via a verified OIDC token.

        Carries the verified issuer, subject, and audience claims from the
        presented JWT.

        - `type: optional "federated_identity_actor"`

          default: federated_identity_actor

        - `issuer: string`

        - `subject: string`

        - `audience: optional array of string`

        - `ip_address: optional string or null`

        - `user_agent: optional string or null`

      - `FederatedActor object`

        An external identity asserted by a trusted provider — a cloud-provider
        gateway or a customer-registered federation issuer — acting without an
        Anthropic-provisioned account or service account.

        - `type: optional "federated_actor"`

          default: federated_actor

        - `provider: Aws or Azure or Gcp or Oidc`

          - `Aws object`

            Asserting party: the AWS account the organization is bound to.

            - `type: optional "aws"`

              default: aws

            - `account_id: string`

            - `signed_principal: string`

              The AWS-signed ARN of the IAM principal that requested the token.

          - `Azure object`

            Asserting party: the Azure subscription the organization is bound to.

            - `type: optional "azure"`

              default: azure

            - `subscription_id: string`

          - `Gcp object`

            Asserting party: the GCP project the organization is bound to.

            - `type: optional "gcp"`

              default: gcp

            - `project_number: string`

          - `Oidc object`

            Asserting party: a customer-registered OIDC federation issuer.

            - `type: optional "oidc"`

              default: oidc

            - `issuer: optional string or null`

              The federation issuer's URL. Null when the presented credential failed verification.

        - `ip_address: optional string or null`

        - `subject: optional string or null`

          The provider's verified identifier for the caller; its form depends on the provider.

        - `user_agent: optional string or null`

      - `AttestedDeviceActor object`

        An attested mobile device authenticated via Apple App Attest.

        - `type: optional "attested_device_actor"`

          default: attested_device_actor

        - `external_client_id: string`

        - `kid_hash: string`

        - `ip_address: optional string or null`

        - `user_agent: optional string or null`

    - `claude_artifact_id: string`

      Tagged ID of the artifact the invitation was for.

    - `claude_artifact_invite_id: string`

      Tagged ID of the invitation that was withdrawn.

    - `invitee_email: string`

      Email address the invitation was sent to. If it was accepted with an account that has a different address, this is a placeholder ending in `@accepted-by-link.invalid`, and the created activity with the same invitation ID has the address.

    - `role: string`

      The access level the invitation granted, for example `reader`.

    - `id: optional string`

      Unique identifier for the activity e.g. 'activity_abcd1234'

    - `created_at: optional string`

      When this activity occurred.

      format: date-time

    - `invitee_user_id: optional string or null`

      Tagged user ID of the account outside the organization that had accepted the invitation; absent when it was withdrawn before anyone accepted.

    - `organization_id: optional string or null`

      Organization ID this activity is associated with

    - `organization_uuid: optional string or null`

      Organization UUID where the activity occurred. Null when the activity is not tied to an organization (for example, login and logout events or calls to the Compliance API).

  - `ClaudeArtifactInviteRoleUpdated object`

    A member changed the access level of an email invitation to an artifact for someone outside the organization, whether the invitation was still pending or had been accepted; recorded in the artifact owner's organization with that member as the actor.

    - `type: optional "claude_artifact_invite_role_updated"`

      default: claude_artifact_invite_role_updated

    - `actor: APIActor or UserActor or UnauthenticatedUserActor or 9 more`

      - `APIActor object`

        - `type: optional "api_actor"`

          default: api_actor

        - `api_key_id: string`

        - `ip_address: string`

        - `user_agent: string`

      - `UserActor object`

        - `type: optional "user_actor"`

          default: user_actor

        - `email_address: string`

          format: email

        - `ip_address: string`

        - `user_agent: string`

        - `user_id: string`

      - `UnauthenticatedUserActor object`

        - `type: optional "unauthenticated_user_actor"`

          default: unauthenticated_user_actor

        - `ip_address: string`

        - `user_agent: string`

        - `unauthenticated_email_address: optional string or null`

          format: email

      - `AnthropicActor object`

        - `type: optional "anthropic_actor"`

          default: anthropic_actor

        - `email_address: optional string or null`

          format: email

      - `SystemActor object`

        Automated background processing performed by Anthropic systems, acting
        without a user or customer credential.

        - `type: optional "system_actor"`

          default: system_actor

        - `service: optional string or null`

          Name of the automated process that performed the action, when known.

      - `AgentActor object`

        An agent acting under its own identity rather than a user's.

        - `type: optional "agent_actor"`

          default: agent_actor

        - `agent_id: string`

          The agent's ID, such as "cagt_01HX...".

      - `AdminAPIKeyActor object`

        - `type: optional "admin_api_key_actor"`

          default: admin_api_key_actor

        - `admin_api_key_id: string`

        - `ip_address: string`

        - `user_agent: string`

      - `ServiceAccountActor object`

        - `type: optional "service_account_actor"`

          default: service_account_actor

        - `ip_address: string`

        - `service_account_id: string`

        - `user_agent: string`

      - `ScimDirectorySyncActor object`

        - `type: optional "scim_directory_sync_actor"`

          default: scim_directory_sync_actor

        - `directory_id: string`

        - `workos_event_id: string`

        - `idp_connection_type: optional string or null`

      - `FederatedIdentityActor object`

        A federated external workload authenticated via a verified OIDC token.

        Carries the verified issuer, subject, and audience claims from the
        presented JWT.

        - `type: optional "federated_identity_actor"`

          default: federated_identity_actor

        - `issuer: string`

        - `subject: string`

        - `audience: optional array of string`

        - `ip_address: optional string or null`

        - `user_agent: optional string or null`

      - `FederatedActor object`

        An external identity asserted by a trusted provider — a cloud-provider
        gateway or a customer-registered federation issuer — acting without an
        Anthropic-provisioned account or service account.

        - `type: optional "federated_actor"`

          default: federated_actor

        - `provider: Aws or Azure or Gcp or Oidc`

          - `Aws object`

            Asserting party: the AWS account the organization is bound to.

            - `type: optional "aws"`

              default: aws

            - `account_id: string`

            - `signed_principal: string`

              The AWS-signed ARN of the IAM principal that requested the token.

          - `Azure object`

            Asserting party: the Azure subscription the organization is bound to.

            - `type: optional "azure"`

              default: azure

            - `subscription_id: string`

          - `Gcp object`

            Asserting party: the GCP project the organization is bound to.

            - `type: optional "gcp"`

              default: gcp

            - `project_number: string`

          - `Oidc object`

            Asserting party: a customer-registered OIDC federation issuer.

            - `type: optional "oidc"`

              default: oidc

            - `issuer: optional string or null`

              The federation issuer's URL. Null when the presented credential failed verification.

        - `ip_address: optional string or null`

        - `subject: optional string or null`

          The provider's verified identifier for the caller; its form depends on the provider.

        - `user_agent: optional string or null`

      - `AttestedDeviceActor object`

        An attested mobile device authenticated via Apple App Attest.

        - `type: optional "attested_device_actor"`

          default: attested_device_actor

        - `external_client_id: string`

        - `kid_hash: string`

        - `ip_address: optional string or null`

        - `user_agent: optional string or null`

    - `claude_artifact_id: string`

      Tagged ID of the artifact the invitation is for.

    - `claude_artifact_invite_id: string`

      Tagged ID of the invitation whose access level was changed.

    - `invitee_email: string`

      Email address the invitation was sent to. If it was accepted with an account that has a different address, this is a placeholder ending in `@accepted-by-link.invalid`, and the created activity with the same invitation ID has the address.

    - `role: string`

      The access level the invitation grants after the change, for example `reader`.

    - `id: optional string`

      Unique identifier for the activity e.g. 'activity_abcd1234'

    - `created_at: optional string`

      When this activity occurred.

      format: date-time

    - `invitee_user_id: optional string or null`

      Tagged user ID of the account outside the organization that had accepted the invitation; absent while the invitation is pending.

    - `organization_id: optional string or null`

      Organization ID this activity is associated with

    - `organization_uuid: optional string or null`

      Organization UUID where the activity occurred. Null when the activity is not tied to an organization (for example, login and logout events or calls to the Compliance API).

    - `previous_role: optional string or null`

      The access level the invitation granted before the change, for example `commenter`.

  - `ClaudeArtifactListingLockUpdated object`

    An organization admin locked an artifact as unlisted, so that its owner cannot list it again, or removed the lock. A lock does not change who can open the artifact.

    - `type: optional "claude_artifact_listing_lock_updated"`

      default: claude_artifact_listing_lock_updated

    - `action: "locked" or "unlocked" or "unspecified"`

      Whether the artifact was locked or unlocked.

      - `"locked"`

      - `"unlocked"`

      - `"unspecified"`

    - `actor: APIActor or UserActor or UnauthenticatedUserActor or 9 more`

      - `APIActor object`

        - `type: optional "api_actor"`

          default: api_actor

        - `api_key_id: string`

        - `ip_address: string`

        - `user_agent: string`

      - `UserActor object`

        - `type: optional "user_actor"`

          default: user_actor

        - `email_address: string`

          format: email

        - `ip_address: string`

        - `user_agent: string`

        - `user_id: string`

      - `UnauthenticatedUserActor object`

        - `type: optional "unauthenticated_user_actor"`

          default: unauthenticated_user_actor

        - `ip_address: string`

        - `user_agent: string`

        - `unauthenticated_email_address: optional string or null`

          format: email

      - `AnthropicActor object`

        - `type: optional "anthropic_actor"`

          default: anthropic_actor

        - `email_address: optional string or null`

          format: email

      - `SystemActor object`

        Automated background processing performed by Anthropic systems, acting
        without a user or customer credential.

        - `type: optional "system_actor"`

          default: system_actor

        - `service: optional string or null`

          Name of the automated process that performed the action, when known.

      - `AgentActor object`

        An agent acting under its own identity rather than a user's.

        - `type: optional "agent_actor"`

          default: agent_actor

        - `agent_id: string`

          The agent's ID, such as "cagt_01HX...".

      - `AdminAPIKeyActor object`

        - `type: optional "admin_api_key_actor"`

          default: admin_api_key_actor

        - `admin_api_key_id: string`

        - `ip_address: string`

        - `user_agent: string`

      - `ServiceAccountActor object`

        - `type: optional "service_account_actor"`

          default: service_account_actor

        - `ip_address: string`

        - `service_account_id: string`

        - `user_agent: string`

      - `ScimDirectorySyncActor object`

        - `type: optional "scim_directory_sync_actor"`

          default: scim_directory_sync_actor

        - `directory_id: string`

        - `workos_event_id: string`

        - `idp_connection_type: optional string or null`

      - `FederatedIdentityActor object`

        A federated external workload authenticated via a verified OIDC token.

        Carries the verified issuer, subject, and audience claims from the
        presented JWT.

        - `type: optional "federated_identity_actor"`

          default: federated_identity_actor

        - `issuer: string`

        - `subject: string`

        - `audience: optional array of string`

        - `ip_address: optional string or null`

        - `user_agent: optional string or null`

      - `FederatedActor object`

        An external identity asserted by a trusted provider — a cloud-provider
        gateway or a customer-registered federation issuer — acting without an
        Anthropic-provisioned account or service account.

        - `type: optional "federated_actor"`

          default: federated_actor

        - `provider: Aws or Azure or Gcp or Oidc`

          - `Aws object`

            Asserting party: the AWS account the organization is bound to.

            - `type: optional "aws"`

              default: aws

            - `account_id: string`

            - `signed_principal: string`

              The AWS-signed ARN of the IAM principal that requested the token.

          - `Azure object`

            Asserting party: the Azure subscription the organization is bound to.

            - `type: optional "azure"`

              default: azure

            - `subscription_id: string`

          - `Gcp object`

            Asserting party: the GCP project the organization is bound to.

            - `type: optional "gcp"`

              default: gcp

            - `project_number: string`

          - `Oidc object`

            Asserting party: a customer-registered OIDC federation issuer.

            - `type: optional "oidc"`

              default: oidc

            - `issuer: optional string or null`

              The federation issuer's URL. Null when the presented credential failed verification.

        - `ip_address: optional string or null`

        - `subject: optional string or null`

          The provider's verified identifier for the caller; its form depends on the provider.

        - `user_agent: optional string or null`

      - `AttestedDeviceActor object`

        An attested mobile device authenticated via Apple App Attest.

        - `type: optional "attested_device_actor"`

          default: attested_device_actor

        - `external_client_id: string`

        - `kid_hash: string`

        - `ip_address: optional string or null`

        - `user_agent: optional string or null`

    - `claude_artifact_id: string`

      Tagged ID of the artifact that was locked or unlocked.

    - `id: optional string`

      Unique identifier for the activity e.g. 'activity_abcd1234'

    - `created_at: optional string`

      When this activity occurred.

      format: date-time

    - `organization_id: optional string or null`

      Organization ID this activity is associated with

    - `organization_uuid: optional string or null`

      Organization UUID where the activity occurred. Null when the activity is not tied to an organization (for example, login and logout events or calls to the Compliance API).

  - `ClaudeArtifactMoved object`

    An artifact was moved into, out of or between folders, by its owner or by someone else, whether or not a folder is shared; an artifact that leaves its folder as part of another event, such as its own deletion or the erasure of an account, might not be recorded as a move.

    - `type: optional "claude_artifact_moved"`

      default: claude_artifact_moved

    - `actor: APIActor or UserActor or UnauthenticatedUserActor or 9 more`

      - `APIActor object`

        - `type: optional "api_actor"`

          default: api_actor

        - `api_key_id: string`

        - `ip_address: string`

        - `user_agent: string`

      - `UserActor object`

        - `type: optional "user_actor"`

          default: user_actor

        - `email_address: string`

          format: email

        - `ip_address: string`

        - `user_agent: string`

        - `user_id: string`

      - `UnauthenticatedUserActor object`

        - `type: optional "unauthenticated_user_actor"`

          default: unauthenticated_user_actor

        - `ip_address: string`

        - `user_agent: string`

        - `unauthenticated_email_address: optional string or null`

          format: email

      - `AnthropicActor object`

        - `type: optional "anthropic_actor"`

          default: anthropic_actor

        - `email_address: optional string or null`

          format: email

      - `SystemActor object`

        Automated background processing performed by Anthropic systems, acting
        without a user or customer credential.

        - `type: optional "system_actor"`

          default: system_actor

        - `service: optional string or null`

          Name of the automated process that performed the action, when known.

      - `AgentActor object`

        An agent acting under its own identity rather than a user's.

        - `type: optional "agent_actor"`

          default: agent_actor

        - `agent_id: string`

          The agent's ID, such as "cagt_01HX...".

      - `AdminAPIKeyActor object`

        - `type: optional "admin_api_key_actor"`

          default: admin_api_key_actor

        - `admin_api_key_id: string`

        - `ip_address: string`

        - `user_agent: string`

      - `ServiceAccountActor object`

        - `type: optional "service_account_actor"`

          default: service_account_actor

        - `ip_address: string`

        - `service_account_id: string`

        - `user_agent: string`

      - `ScimDirectorySyncActor object`

        - `type: optional "scim_directory_sync_actor"`

          default: scim_directory_sync_actor

        - `directory_id: string`

        - `workos_event_id: string`

        - `idp_connection_type: optional string or null`

      - `FederatedIdentityActor object`

        A federated external workload authenticated via a verified OIDC token.

        Carries the verified issuer, subject, and audience claims from the
        presented JWT.

        - `type: optional "federated_identity_actor"`

          default: federated_identity_actor

        - `issuer: string`

        - `subject: string`

        - `audience: optional array of string`

        - `ip_address: optional string or null`

        - `user_agent: optional string or null`

      - `FederatedActor object`

        An external identity asserted by a trusted provider — a cloud-provider
        gateway or a customer-registered federation issuer — acting without an
        Anthropic-provisioned account or service account.

        - `type: optional "federated_actor"`

          default: federated_actor

        - `provider: Aws or Azure or Gcp or Oidc`

          - `Aws object`

            Asserting party: the AWS account the organization is bound to.

            - `type: optional "aws"`

              default: aws

            - `account_id: string`

            - `signed_principal: string`

              The AWS-signed ARN of the IAM principal that requested the token.

          - `Azure object`

            Asserting party: the Azure subscription the organization is bound to.

            - `type: optional "azure"`

              default: azure

            - `subscription_id: string`

          - `Gcp object`

            Asserting party: the GCP project the organization is bound to.

            - `type: optional "gcp"`

              default: gcp

            - `project_number: string`

          - `Oidc object`

            Asserting party: a customer-registered OIDC federation issuer.

            - `type: optional "oidc"`

              default: oidc

            - `issuer: optional string or null`

              The federation issuer's URL. Null when the presented credential failed verification.

        - `ip_address: optional string or null`

        - `subject: optional string or null`

          The provider's verified identifier for the caller; its form depends on the provider.

        - `user_agent: optional string or null`

      - `AttestedDeviceActor object`

        An attested mobile device authenticated via Apple App Attest.

        - `type: optional "attested_device_actor"`

          default: attested_device_actor

        - `external_client_id: string`

        - `kid_hash: string`

        - `ip_address: optional string or null`

        - `user_agent: optional string or null`

    - `claude_artifact_id: string`

      Tagged ID of the artifact that was moved.

    - `id: optional string`

      Unique identifier for the activity e.g. 'activity_abcd1234'

    - `created_at: optional string`

      When this activity occurred.

      format: date-time

    - `member_gained_count: optional number or null`

      The number of people with whom the folder holding the artifact, or a folder containing that folder, was individually shared after the move and none was before; people reached only through a group or organization-wide sharing are not counted, so zero does not mean that nobody gained access, and all four counts are absent when they could not be determined.

    - `member_lost_count: optional number or null`

      The number of people with whom the folder holding the artifact, or a folder containing that folder, was individually shared before the move and none was after; people who had access only through a group or organization-wide sharing are not counted, so zero does not mean that nobody lost access, and those counted may still have access to the artifact another way.

    - `member_lowered_count: optional number or null`

      The number of people whose individually shared access level, through the folder holding the artifact and the folders containing that folder, was lower after the move than before.

    - `member_raised_count: optional number or null`

      The number of people whose individually shared access level, through the folder holding the artifact and the folders containing that folder, was higher after the move than before.

    - `moved_by_owner: optional boolean or null`

      True when the person who moved the artifact was its owner, false when it was someone else.

    - `organization_id: optional string or null`

      Organization ID this activity is associated with

    - `organization_uuid: optional string or null`

      Organization UUID where the activity occurred. Null when the activity is not tied to an organization (for example, login and logout events or calls to the Compliance API).

    - `parent_claude_artifact_folder_id: optional string or null`

      Tagged ID ("cfld_...") of the folder the artifact was in after the move; absent when it was left in no folder.

    - `previous_parent_claude_artifact_folder_id: optional string or null`

      Tagged ID ("cfld_...") of the folder the artifact was in before the move; absent when it was in no folder, or when that could not be determined.

  - `ClaudeArtifactOrganizationPinUpdated object`

    An artifact was pinned so that members see it first among the organization's shared artifacts, or the pin was removed. Pinning does not change who can open the artifact.

    - `type: optional "claude_artifact_organization_pin_updated"`

      default: claude_artifact_organization_pin_updated

    - `action: "pinned" or "unpinned" or "unspecified"`

      Whether the artifact was pinned or unpinned.

      - `"pinned"`

      - `"unpinned"`

      - `"unspecified"`

    - `actor: APIActor or UserActor or UnauthenticatedUserActor or 9 more`

      - `APIActor object`

        - `type: optional "api_actor"`

          default: api_actor

        - `api_key_id: string`

        - `ip_address: string`

        - `user_agent: string`

      - `UserActor object`

        - `type: optional "user_actor"`

          default: user_actor

        - `email_address: string`

          format: email

        - `ip_address: string`

        - `user_agent: string`

        - `user_id: string`

      - `UnauthenticatedUserActor object`

        - `type: optional "unauthenticated_user_actor"`

          default: unauthenticated_user_actor

        - `ip_address: string`

        - `user_agent: string`

        - `unauthenticated_email_address: optional string or null`

          format: email

      - `AnthropicActor object`

        - `type: optional "anthropic_actor"`

          default: anthropic_actor

        - `email_address: optional string or null`

          format: email

      - `SystemActor object`

        Automated background processing performed by Anthropic systems, acting
        without a user or customer credential.

        - `type: optional "system_actor"`

          default: system_actor

        - `service: optional string or null`

          Name of the automated process that performed the action, when known.

      - `AgentActor object`

        An agent acting under its own identity rather than a user's.

        - `type: optional "agent_actor"`

          default: agent_actor

        - `agent_id: string`

          The agent's ID, such as "cagt_01HX...".

      - `AdminAPIKeyActor object`

        - `type: optional "admin_api_key_actor"`

          default: admin_api_key_actor

        - `admin_api_key_id: string`

        - `ip_address: string`

        - `user_agent: string`

      - `ServiceAccountActor object`

        - `type: optional "service_account_actor"`

          default: service_account_actor

        - `ip_address: string`

        - `service_account_id: string`

        - `user_agent: string`

      - `ScimDirectorySyncActor object`

        - `type: optional "scim_directory_sync_actor"`

          default: scim_directory_sync_actor

        - `directory_id: string`

        - `workos_event_id: string`

        - `idp_connection_type: optional string or null`

      - `FederatedIdentityActor object`

        A federated external workload authenticated via a verified OIDC token.

        Carries the verified issuer, subject, and audience claims from the
        presented JWT.

        - `type: optional "federated_identity_actor"`

          default: federated_identity_actor

        - `issuer: string`

        - `subject: string`

        - `audience: optional array of string`

        - `ip_address: optional string or null`

        - `user_agent: optional string or null`

      - `FederatedActor object`

        An external identity asserted by a trusted provider — a cloud-provider
        gateway or a customer-registered federation issuer — acting without an
        Anthropic-provisioned account or service account.

        - `type: optional "federated_actor"`

          default: federated_actor

        - `provider: Aws or Azure or Gcp or Oidc`

          - `Aws object`

            Asserting party: the AWS account the organization is bound to.

            - `type: optional "aws"`

              default: aws

            - `account_id: string`

            - `signed_principal: string`

              The AWS-signed ARN of the IAM principal that requested the token.

          - `Azure object`

            Asserting party: the Azure subscription the organization is bound to.

            - `type: optional "azure"`

              default: azure

            - `subscription_id: string`

          - `Gcp object`

            Asserting party: the GCP project the organization is bound to.

            - `type: optional "gcp"`

              default: gcp

            - `project_number: string`

          - `Oidc object`

            Asserting party: a customer-registered OIDC federation issuer.

            - `type: optional "oidc"`

              default: oidc

            - `issuer: optional string or null`

              The federation issuer's URL. Null when the presented credential failed verification.

        - `ip_address: optional string or null`

        - `subject: optional string or null`

          The provider's verified identifier for the caller; its form depends on the provider.

        - `user_agent: optional string or null`

      - `AttestedDeviceActor object`

        An attested mobile device authenticated via Apple App Attest.

        - `type: optional "attested_device_actor"`

          default: attested_device_actor

        - `external_client_id: string`

        - `kid_hash: string`

        - `ip_address: optional string or null`

        - `user_agent: optional string or null`

    - `claude_artifact_id: string`

      Tagged ID of the artifact that was pinned or unpinned.

    - `id: optional string`

      Unique identifier for the activity e.g. 'activity_abcd1234'

    - `created_at: optional string`

      When this activity occurred.

      format: date-time

    - `group_id: optional string or null`

      Tagged ID of the group the pin is for; absent when it is for the whole organization.

    - `organization_id: optional string or null`

      Organization ID this activity is associated with

    - `organization_uuid: optional string or null`

      Organization UUID where the activity occurred. Null when the activity is not tied to an organization (for example, login and logout events or calls to the Compliance API).

  - `ClaudeArtifactPartnerSendRequested object`

    A member used "Send to" on an artifact to ask Claude to make a copy in a partner application, whether or not Claude made it; the member's Claude app reports these requests, and some may not be recorded.

    - `type: optional "claude_artifact_partner_send_requested"`

      default: claude_artifact_partner_send_requested

    - `actor: APIActor or UserActor or UnauthenticatedUserActor or 9 more`

      - `APIActor object`

        - `type: optional "api_actor"`

          default: api_actor

        - `api_key_id: string`

        - `ip_address: string`

        - `user_agent: string`

      - `UserActor object`

        - `type: optional "user_actor"`

          default: user_actor

        - `email_address: string`

          format: email

        - `ip_address: string`

        - `user_agent: string`

        - `user_id: string`

      - `UnauthenticatedUserActor object`

        - `type: optional "unauthenticated_user_actor"`

          default: unauthenticated_user_actor

        - `ip_address: string`

        - `user_agent: string`

        - `unauthenticated_email_address: optional string or null`

          format: email

      - `AnthropicActor object`

        - `type: optional "anthropic_actor"`

          default: anthropic_actor

        - `email_address: optional string or null`

          format: email

      - `SystemActor object`

        Automated background processing performed by Anthropic systems, acting
        without a user or customer credential.

        - `type: optional "system_actor"`

          default: system_actor

        - `service: optional string or null`

          Name of the automated process that performed the action, when known.

      - `AgentActor object`

        An agent acting under its own identity rather than a user's.

        - `type: optional "agent_actor"`

          default: agent_actor

        - `agent_id: string`

          The agent's ID, such as "cagt_01HX...".

      - `AdminAPIKeyActor object`

        - `type: optional "admin_api_key_actor"`

          default: admin_api_key_actor

        - `admin_api_key_id: string`

        - `ip_address: string`

        - `user_agent: string`

      - `ServiceAccountActor object`

        - `type: optional "service_account_actor"`

          default: service_account_actor

        - `ip_address: string`

        - `service_account_id: string`

        - `user_agent: string`

      - `ScimDirectorySyncActor object`

        - `type: optional "scim_directory_sync_actor"`

          default: scim_directory_sync_actor

        - `directory_id: string`

        - `workos_event_id: string`

        - `idp_connection_type: optional string or null`

      - `FederatedIdentityActor object`

        A federated external workload authenticated via a verified OIDC token.

        Carries the verified issuer, subject, and audience claims from the
        presented JWT.

        - `type: optional "federated_identity_actor"`

          default: federated_identity_actor

        - `issuer: string`

        - `subject: string`

        - `audience: optional array of string`

        - `ip_address: optional string or null`

        - `user_agent: optional string or null`

      - `FederatedActor object`

        An external identity asserted by a trusted provider — a cloud-provider
        gateway or a customer-registered federation issuer — acting without an
        Anthropic-provisioned account or service account.

        - `type: optional "federated_actor"`

          default: federated_actor

        - `provider: Aws or Azure or Gcp or Oidc`

          - `Aws object`

            Asserting party: the AWS account the organization is bound to.

            - `type: optional "aws"`

              default: aws

            - `account_id: string`

            - `signed_principal: string`

              The AWS-signed ARN of the IAM principal that requested the token.

          - `Azure object`

            Asserting party: the Azure subscription the organization is bound to.

            - `type: optional "azure"`

              default: azure

            - `subscription_id: string`

          - `Gcp object`

            Asserting party: the GCP project the organization is bound to.

            - `type: optional "gcp"`

              default: gcp

            - `project_number: string`

          - `Oidc object`

            Asserting party: a customer-registered OIDC federation issuer.

            - `type: optional "oidc"`

              default: oidc

            - `issuer: optional string or null`

              The federation issuer's URL. Null when the presented credential failed verification.

        - `ip_address: optional string or null`

        - `subject: optional string or null`

          The provider's verified identifier for the caller; its form depends on the provider.

        - `user_agent: optional string or null`

      - `AttestedDeviceActor object`

        An attested mobile device authenticated via Apple App Attest.

        - `type: optional "attested_device_actor"`

          default: attested_device_actor

        - `external_client_id: string`

        - `kid_hash: string`

        - `ip_address: optional string or null`

        - `user_agent: optional string or null`

    - `claude_artifact_id: string`

      Tagged ID of the artifact.

    - `partner_mcp_directory_server_id: string`

      Tagged ID of the partner's MCP directory listing (the listing's public ID), as reported by the member's Claude app. It is not independently verified.

    - `id: optional string`

      Unique identifier for the activity e.g. 'activity_abcd1234'

    - `created_at: optional string`

      When this activity occurred.

      format: date-time

    - `organization_id: optional string or null`

      Organization ID this activity is associated with

    - `organization_uuid: optional string or null`

      Organization UUID where the activity occurred. Null when the activity is not tied to an organization (for example, login and logout events or calls to the Compliance API).

  - `ClaudeArtifactSentToPartner object`

    A member sent an export of an artifact to a partner application ("Send to …" on the artifact; a partner is a third-party application listed in Claude's connector directory): a file exported from the artifact was made available over a temporary link for the chosen partner to fetch. One activity is recorded per send, in the artifact owner's organization with the sending member as actor, whether or not the partner then retrieved the file; the partner's own import of the file is not part of this record. The file's name and contents are not recorded.

    - `type: optional "claude_artifact_sent_to_partner"`

      default: claude_artifact_sent_to_partner

    - `actor: APIActor or UserActor or UnauthenticatedUserActor or 9 more`

      - `APIActor object`

        - `type: optional "api_actor"`

          default: api_actor

        - `api_key_id: string`

        - `ip_address: string`

        - `user_agent: string`

      - `UserActor object`

        - `type: optional "user_actor"`

          default: user_actor

        - `email_address: string`

          format: email

        - `ip_address: string`

        - `user_agent: string`

        - `user_id: string`

      - `UnauthenticatedUserActor object`

        - `type: optional "unauthenticated_user_actor"`

          default: unauthenticated_user_actor

        - `ip_address: string`

        - `user_agent: string`

        - `unauthenticated_email_address: optional string or null`

          format: email

      - `AnthropicActor object`

        - `type: optional "anthropic_actor"`

          default: anthropic_actor

        - `email_address: optional string or null`

          format: email

      - `SystemActor object`

        Automated background processing performed by Anthropic systems, acting
        without a user or customer credential.

        - `type: optional "system_actor"`

          default: system_actor

        - `service: optional string or null`

          Name of the automated process that performed the action, when known.

      - `AgentActor object`

        An agent acting under its own identity rather than a user's.

        - `type: optional "agent_actor"`

          default: agent_actor

        - `agent_id: string`

          The agent's ID, such as "cagt_01HX...".

      - `AdminAPIKeyActor object`

        - `type: optional "admin_api_key_actor"`

          default: admin_api_key_actor

        - `admin_api_key_id: string`

        - `ip_address: string`

        - `user_agent: string`

      - `ServiceAccountActor object`

        - `type: optional "service_account_actor"`

          default: service_account_actor

        - `ip_address: string`

        - `service_account_id: string`

        - `user_agent: string`

      - `ScimDirectorySyncActor object`

        - `type: optional "scim_directory_sync_actor"`

          default: scim_directory_sync_actor

        - `directory_id: string`

        - `workos_event_id: string`

        - `idp_connection_type: optional string or null`

      - `FederatedIdentityActor object`

        A federated external workload authenticated via a verified OIDC token.

        Carries the verified issuer, subject, and audience claims from the
        presented JWT.

        - `type: optional "federated_identity_actor"`

          default: federated_identity_actor

        - `issuer: string`

        - `subject: string`

        - `audience: optional array of string`

        - `ip_address: optional string or null`

        - `user_agent: optional string or null`

      - `FederatedActor object`

        An external identity asserted by a trusted provider — a cloud-provider
        gateway or a customer-registered federation issuer — acting without an
        Anthropic-provisioned account or service account.

        - `type: optional "federated_actor"`

          default: federated_actor

        - `provider: Aws or Azure or Gcp or Oidc`

          - `Aws object`

            Asserting party: the AWS account the organization is bound to.

            - `type: optional "aws"`

              default: aws

            - `account_id: string`

            - `signed_principal: string`

              The AWS-signed ARN of the IAM principal that requested the token.

          - `Azure object`

            Asserting party: the Azure subscription the organization is bound to.

            - `type: optional "azure"`

              default: azure

            - `subscription_id: string`

          - `Gcp object`

            Asserting party: the GCP project the organization is bound to.

            - `type: optional "gcp"`

              default: gcp

            - `project_number: string`

          - `Oidc object`

            Asserting party: a customer-registered OIDC federation issuer.

            - `type: optional "oidc"`

              default: oidc

            - `issuer: optional string or null`

              The federation issuer's URL. Null when the presented credential failed verification.

        - `ip_address: optional string or null`

        - `subject: optional string or null`

          The provider's verified identifier for the caller; its form depends on the provider.

        - `user_agent: optional string or null`

      - `AttestedDeviceActor object`

        An attested mobile device authenticated via Apple App Attest.

        - `type: optional "attested_device_actor"`

          default: attested_device_actor

        - `external_client_id: string`

        - `kid_hash: string`

        - `ip_address: optional string or null`

        - `user_agent: optional string or null`

    - `claude_artifact_id: string`

      Tagged ID of the artifact the file was exported from.

    - `claude_artifact_send_id: string`

      Tagged ID of this send; a new one for every link created, so two sends of the same artifact to the same partner are distinct.

    - `claude_artifact_version_id: string`

      The version of the artifact served to the member when they sent it.

    - `mime_type: string`

      MIME type of the exported file, for example `text/html`.

    - `size_bytes: number`

      Size of the exported file in bytes.

    - `id: optional string`

      Unique identifier for the activity e.g. 'activity_abcd1234'

    - `created_at: optional string`

      When this activity occurred.

      format: date-time

    - `organization_id: optional string or null`

      Organization ID this activity is associated with

    - `organization_uuid: optional string or null`

      Organization UUID where the activity occurred. Null when the activity is not tied to an organization (for example, login and logout events or calls to the Compliance API).

    - `partner_mcp_directory_server_id: optional string or null`

      Tagged ID of the partner's MCP directory listing (the listing's public ID), as reported by the member's Claude app when it sent the file. It is not independently verified, and is absent when the app did not report a valid listing ID.

  - `ClaudeArtifactTypeDefaultUpdated object`

    An organization's default artifact for an artifact type (for example, its default design system) was set or cleared. Neither artifact named is itself modified.

    - `type: optional "claude_artifact_type_default_updated"`

      default: claude_artifact_type_default_updated

    - `action: "cleared" or "set" or "unspecified"`

      Whether the default was set or cleared.

      - `"cleared"`

      - `"set"`

      - `"unspecified"`

    - `actor: APIActor or UserActor or UnauthenticatedUserActor or 9 more`

      - `APIActor object`

        - `type: optional "api_actor"`

          default: api_actor

        - `api_key_id: string`

        - `ip_address: string`

        - `user_agent: string`

      - `UserActor object`

        - `type: optional "user_actor"`

          default: user_actor

        - `email_address: string`

          format: email

        - `ip_address: string`

        - `user_agent: string`

        - `user_id: string`

      - `UnauthenticatedUserActor object`

        - `type: optional "unauthenticated_user_actor"`

          default: unauthenticated_user_actor

        - `ip_address: string`

        - `user_agent: string`

        - `unauthenticated_email_address: optional string or null`

          format: email

      - `AnthropicActor object`

        - `type: optional "anthropic_actor"`

          default: anthropic_actor

        - `email_address: optional string or null`

          format: email

      - `SystemActor object`

        Automated background processing performed by Anthropic systems, acting
        without a user or customer credential.

        - `type: optional "system_actor"`

          default: system_actor

        - `service: optional string or null`

          Name of the automated process that performed the action, when known.

      - `AgentActor object`

        An agent acting under its own identity rather than a user's.

        - `type: optional "agent_actor"`

          default: agent_actor

        - `agent_id: string`

          The agent's ID, such as "cagt_01HX...".

      - `AdminAPIKeyActor object`

        - `type: optional "admin_api_key_actor"`

          default: admin_api_key_actor

        - `admin_api_key_id: string`

        - `ip_address: string`

        - `user_agent: string`

      - `ServiceAccountActor object`

        - `type: optional "service_account_actor"`

          default: service_account_actor

        - `ip_address: string`

        - `service_account_id: string`

        - `user_agent: string`

      - `ScimDirectorySyncActor object`

        - `type: optional "scim_directory_sync_actor"`

          default: scim_directory_sync_actor

        - `directory_id: string`

        - `workos_event_id: string`

        - `idp_connection_type: optional string or null`

      - `FederatedIdentityActor object`

        A federated external workload authenticated via a verified OIDC token.

        Carries the verified issuer, subject, and audience claims from the
        presented JWT.

        - `type: optional "federated_identity_actor"`

          default: federated_identity_actor

        - `issuer: string`

        - `subject: string`

        - `audience: optional array of string`

        - `ip_address: optional string or null`

        - `user_agent: optional string or null`

      - `FederatedActor object`

        An external identity asserted by a trusted provider — a cloud-provider
        gateway or a customer-registered federation issuer — acting without an
        Anthropic-provisioned account or service account.

        - `type: optional "federated_actor"`

          default: federated_actor

        - `provider: Aws or Azure or Gcp or Oidc`

          - `Aws object`

            Asserting party: the AWS account the organization is bound to.

            - `type: optional "aws"`

              default: aws

            - `account_id: string`

            - `signed_principal: string`

              The AWS-signed ARN of the IAM principal that requested the token.

          - `Azure object`

            Asserting party: the Azure subscription the organization is bound to.

            - `type: optional "azure"`

              default: azure

            - `subscription_id: string`

          - `Gcp object`

            Asserting party: the GCP project the organization is bound to.

            - `type: optional "gcp"`

              default: gcp

            - `project_number: string`

          - `Oidc object`

            Asserting party: a customer-registered OIDC federation issuer.

            - `type: optional "oidc"`

              default: oidc

            - `issuer: optional string or null`

              The federation issuer's URL. Null when the presented credential failed verification.

        - `ip_address: optional string or null`

        - `subject: optional string or null`

          The provider's verified identifier for the caller; its form depends on the provider.

        - `user_agent: optional string or null`

      - `AttestedDeviceActor object`

        An attested mobile device authenticated via Apple App Attest.

        - `type: optional "attested_device_actor"`

          default: attested_device_actor

        - `external_client_id: string`

        - `kid_hash: string`

        - `ip_address: optional string or null`

        - `user_agent: optional string or null`

    - `claude_artifact_id: string`

      Tagged ID of the artifact that was made the default, or of the artifact that was the default until it was cleared.

    - `scope: "org" or "unspecified"`

      Whose default changed.

      - `"org"`

      - `"unspecified"`

    - `type_claude_artifact_id: string`

      Tagged ID of the published artifact that defines the template (for example, the design-system template) whose default changed.

    - `id: optional string`

      Unique identifier for the activity e.g. 'activity_abcd1234'

    - `created_at: optional string`

      When this activity occurred.

      format: date-time

    - `organization_id: optional string or null`

      Organization ID this activity is associated with

    - `organization_uuid: optional string or null`

      Organization UUID where the activity occurred. Null when the activity is not tied to an organization (for example, login and logout events or calls to the Compliance API).

  - `ClaudeArtifactTypePinUpdated object`

    An artifact was pinned or unpinned for an artifact type (for example, a design system was pinned so every member sees it in their picker). Neither artifact named is itself modified, and pinning does not change who can open it.

    - `type: optional "claude_artifact_type_pin_updated"`

      default: claude_artifact_type_pin_updated

    - `action: "pinned" or "unpinned" or "unspecified"`

      Whether the artifact was pinned or unpinned.

      - `"pinned"`

      - `"unpinned"`

      - `"unspecified"`

    - `actor: APIActor or UserActor or UnauthenticatedUserActor or 9 more`

      - `APIActor object`

        - `type: optional "api_actor"`

          default: api_actor

        - `api_key_id: string`

        - `ip_address: string`

        - `user_agent: string`

      - `UserActor object`

        - `type: optional "user_actor"`

          default: user_actor

        - `email_address: string`

          format: email

        - `ip_address: string`

        - `user_agent: string`

        - `user_id: string`

      - `UnauthenticatedUserActor object`

        - `type: optional "unauthenticated_user_actor"`

          default: unauthenticated_user_actor

        - `ip_address: string`

        - `user_agent: string`

        - `unauthenticated_email_address: optional string or null`

          format: email

      - `AnthropicActor object`

        - `type: optional "anthropic_actor"`

          default: anthropic_actor

        - `email_address: optional string or null`

          format: email

      - `SystemActor object`

        Automated background processing performed by Anthropic systems, acting
        without a user or customer credential.

        - `type: optional "system_actor"`

          default: system_actor

        - `service: optional string or null`

          Name of the automated process that performed the action, when known.

      - `AgentActor object`

        An agent acting under its own identity rather than a user's.

        - `type: optional "agent_actor"`

          default: agent_actor

        - `agent_id: string`

          The agent's ID, such as "cagt_01HX...".

      - `AdminAPIKeyActor object`

        - `type: optional "admin_api_key_actor"`

          default: admin_api_key_actor

        - `admin_api_key_id: string`

        - `ip_address: string`

        - `user_agent: string`

      - `ServiceAccountActor object`

        - `type: optional "service_account_actor"`

          default: service_account_actor

        - `ip_address: string`

        - `service_account_id: string`

        - `user_agent: string`

      - `ScimDirectorySyncActor object`

        - `type: optional "scim_directory_sync_actor"`

          default: scim_directory_sync_actor

        - `directory_id: string`

        - `workos_event_id: string`

        - `idp_connection_type: optional string or null`

      - `FederatedIdentityActor object`

        A federated external workload authenticated via a verified OIDC token.

        Carries the verified issuer, subject, and audience claims from the
        presented JWT.

        - `type: optional "federated_identity_actor"`

          default: federated_identity_actor

        - `issuer: string`

        - `subject: string`

        - `audience: optional array of string`

        - `ip_address: optional string or null`

        - `user_agent: optional string or null`

      - `FederatedActor object`

        An external identity asserted by a trusted provider — a cloud-provider
        gateway or a customer-registered federation issuer — acting without an
        Anthropic-provisioned account or service account.

        - `type: optional "federated_actor"`

          default: federated_actor

        - `provider: Aws or Azure or Gcp or Oidc`

          - `Aws object`

            Asserting party: the AWS account the organization is bound to.

            - `type: optional "aws"`

              default: aws

            - `account_id: string`

            - `signed_principal: string`

              The AWS-signed ARN of the IAM principal that requested the token.

          - `Azure object`

            Asserting party: the Azure subscription the organization is bound to.

            - `type: optional "azure"`

              default: azure

            - `subscription_id: string`

          - `Gcp object`

            Asserting party: the GCP project the organization is bound to.

            - `type: optional "gcp"`

              default: gcp

            - `project_number: string`

          - `Oidc object`

            Asserting party: a customer-registered OIDC federation issuer.

            - `type: optional "oidc"`

              default: oidc

            - `issuer: optional string or null`

              The federation issuer's URL. Null when the presented credential failed verification.

        - `ip_address: optional string or null`

        - `subject: optional string or null`

          The provider's verified identifier for the caller; its form depends on the provider.

        - `user_agent: optional string or null`

      - `AttestedDeviceActor object`

        An attested mobile device authenticated via Apple App Attest.

        - `type: optional "attested_device_actor"`

          default: attested_device_actor

        - `external_client_id: string`

        - `kid_hash: string`

        - `ip_address: optional string or null`

        - `user_agent: optional string or null`

    - `claude_artifact_id: string`

      Tagged ID of the artifact that was pinned or unpinned.

    - `type_claude_artifact_id: string`

      Tagged ID of the published artifact that defines the template (for example, the design-system template) the pin belongs to.

    - `id: optional string`

      Unique identifier for the activity e.g. 'activity_abcd1234'

    - `created_at: optional string`

      When this activity occurred.

      format: date-time

    - `organization_id: optional string or null`

      Organization ID this activity is associated with

    - `organization_uuid: optional string or null`

      Organization UUID where the activity occurred. Null when the activity is not tied to an organization (for example, login and logout events or calls to the Compliance API).

  - `ClaudeChatAccessFailed object`

    A user was denied access to a Claude.ai chat conversation.

    - `type: optional "claude_chat_access_failed"`

      default: claude_chat_access_failed

    - `actor: APIActor or UserActor or UnauthenticatedUserActor or 9 more`

      - `APIActor object`

        - `type: optional "api_actor"`

          default: api_actor

        - `api_key_id: string`

        - `ip_address: string`

        - `user_agent: string`

      - `UserActor object`

        - `type: optional "user_actor"`

          default: user_actor

        - `email_address: string`

          format: email

        - `ip_address: string`

        - `user_agent: string`

        - `user_id: string`

      - `UnauthenticatedUserActor object`

        - `type: optional "unauthenticated_user_actor"`

          default: unauthenticated_user_actor

        - `ip_address: string`

        - `user_agent: string`

        - `unauthenticated_email_address: optional string or null`

          format: email

      - `AnthropicActor object`

        - `type: optional "anthropic_actor"`

          default: anthropic_actor

        - `email_address: optional string or null`

          format: email

      - `SystemActor object`

        Automated background processing performed by Anthropic systems, acting
        without a user or customer credential.

        - `type: optional "system_actor"`

          default: system_actor

        - `service: optional string or null`

          Name of the automated process that performed the action, when known.

      - `AgentActor object`

        An agent acting under its own identity rather than a user's.

        - `type: optional "agent_actor"`

          default: agent_actor

        - `agent_id: string`

          The agent's ID, such as "cagt_01HX...".

      - `AdminAPIKeyActor object`

        - `type: optional "admin_api_key_actor"`

          default: admin_api_key_actor

        - `admin_api_key_id: string`

        - `ip_address: string`

        - `user_agent: string`

      - `ServiceAccountActor object`

        - `type: optional "service_account_actor"`

          default: service_account_actor

        - `ip_address: string`

        - `service_account_id: string`

        - `user_agent: string`

      - `ScimDirectorySyncActor object`

        - `type: optional "scim_directory_sync_actor"`

          default: scim_directory_sync_actor

        - `directory_id: string`

        - `workos_event_id: string`

        - `idp_connection_type: optional string or null`

      - `FederatedIdentityActor object`

        A federated external workload authenticated via a verified OIDC token.

        Carries the verified issuer, subject, and audience claims from the
        presented JWT.

        - `type: optional "federated_identity_actor"`

          default: federated_identity_actor

        - `issuer: string`

        - `subject: string`

        - `audience: optional array of string`

        - `ip_address: optional string or null`

        - `user_agent: optional string or null`

      - `FederatedActor object`

        An external identity asserted by a trusted provider — a cloud-provider
        gateway or a customer-registered federation issuer — acting without an
        Anthropic-provisioned account or service account.

        - `type: optional "federated_actor"`

          default: federated_actor

        - `provider: Aws or Azure or Gcp or Oidc`

          - `Aws object`

            Asserting party: the AWS account the organization is bound to.

            - `type: optional "aws"`

              default: aws

            - `account_id: string`

            - `signed_principal: string`

              The AWS-signed ARN of the IAM principal that requested the token.

          - `Azure object`

            Asserting party: the Azure subscription the organization is bound to.

            - `type: optional "azure"`

              default: azure

            - `subscription_id: string`

          - `Gcp object`

            Asserting party: the GCP project the organization is bound to.

            - `type: optional "gcp"`

              default: gcp

            - `project_number: string`

          - `Oidc object`

            Asserting party: a customer-registered OIDC federation issuer.

            - `type: optional "oidc"`

              default: oidc

            - `issuer: optional string or null`

              The federation issuer's URL. Null when the presented credential failed verification.

        - `ip_address: optional string or null`

        - `subject: optional string or null`

          The provider's verified identifier for the caller; its form depends on the provider.

        - `user_agent: optional string or null`

      - `AttestedDeviceActor object`

        An attested mobile device authenticated via Apple App Attest.

        - `type: optional "attested_device_actor"`

          default: attested_device_actor

        - `external_client_id: string`

        - `kid_hash: string`

        - `ip_address: optional string or null`

        - `user_agent: optional string or null`

    - `claude_chat_id: string`

      The chat conversation the user was denied access to, e.g. "claude_chat_01Ab...".

    - `id: optional string`

      Unique identifier for the activity e.g. 'activity_abcd1234'

    - `created_at: optional string`

      When this activity occurred.

      format: date-time

    - `organization_id: optional string or null`

      Organization ID this activity is associated with

    - `organization_uuid: optional string or null`

      Organization UUID where the activity occurred. Null when the activity is not tied to an organization (for example, login and logout events or calls to the Compliance API).

  - `ClaudeChatCreated object`

    User created a chat.

    - `type: optional "claude_chat_created"`

      default: claude_chat_created

    - `actor: APIActor or UserActor or UnauthenticatedUserActor or 9 more`

      - `APIActor object`

        - `type: optional "api_actor"`

          default: api_actor

        - `api_key_id: string`

        - `ip_address: string`

        - `user_agent: string`

      - `UserActor object`

        - `type: optional "user_actor"`

          default: user_actor

        - `email_address: string`

          format: email

        - `ip_address: string`

        - `user_agent: string`

        - `user_id: string`

      - `UnauthenticatedUserActor object`

        - `type: optional "unauthenticated_user_actor"`

          default: unauthenticated_user_actor

        - `ip_address: string`

        - `user_agent: string`

        - `unauthenticated_email_address: optional string or null`

          format: email

      - `AnthropicActor object`

        - `type: optional "anthropic_actor"`

          default: anthropic_actor

        - `email_address: optional string or null`

          format: email

      - `SystemActor object`

        Automated background processing performed by Anthropic systems, acting
        without a user or customer credential.

        - `type: optional "system_actor"`

          default: system_actor

        - `service: optional string or null`

          Name of the automated process that performed the action, when known.

      - `AgentActor object`

        An agent acting under its own identity rather than a user's.

        - `type: optional "agent_actor"`

          default: agent_actor

        - `agent_id: string`

          The agent's ID, such as "cagt_01HX...".

      - `AdminAPIKeyActor object`

        - `type: optional "admin_api_key_actor"`

          default: admin_api_key_actor

        - `admin_api_key_id: string`

        - `ip_address: string`

        - `user_agent: string`

      - `ServiceAccountActor object`

        - `type: optional "service_account_actor"`

          default: service_account_actor

        - `ip_address: string`

        - `service_account_id: string`

        - `user_agent: string`

      - `ScimDirectorySyncActor object`

        - `type: optional "scim_directory_sync_actor"`

          default: scim_directory_sync_actor

        - `directory_id: string`

        - `workos_event_id: string`

        - `idp_connection_type: optional string or null`

      - `FederatedIdentityActor object`

        A federated external workload authenticated via a verified OIDC token.

        Carries the verified issuer, subject, and audience claims from the
        presented JWT.

        - `type: optional "federated_identity_actor"`

          default: federated_identity_actor

        - `issuer: string`

        - `subject: string`

        - `audience: optional array of string`

        - `ip_address: optional string or null`

        - `user_agent: optional string or null`

      - `FederatedActor object`

        An external identity asserted by a trusted provider — a cloud-provider
        gateway or a customer-registered federation issuer — acting without an
        Anthropic-provisioned account or service account.

        - `type: optional "federated_actor"`

          default: federated_actor

        - `provider: Aws or Azure or Gcp or Oidc`

          - `Aws object`

            Asserting party: the AWS account the organization is bound to.

            - `type: optional "aws"`

              default: aws

            - `account_id: string`

            - `signed_principal: string`

              The AWS-signed ARN of the IAM principal that requested the token.

          - `Azure object`

            Asserting party: the Azure subscription the organization is bound to.

            - `type: optional "azure"`

              default: azure

            - `subscription_id: string`

          - `Gcp object`

            Asserting party: the GCP project the organization is bound to.

            - `type: optional "gcp"`

              default: gcp

            - `project_number: string`

          - `Oidc object`

            Asserting party: a customer-registered OIDC federation issuer.

            - `type: optional "oidc"`

              default: oidc

            - `issuer: optional string or null`

              The federation issuer's URL. Null when the presented credential failed verification.

        - `ip_address: optional string or null`

        - `subject: optional string or null`

          The provider's verified identifier for the caller; its form depends on the provider.

        - `user_agent: optional string or null`

      - `AttestedDeviceActor object`

        An attested mobile device authenticated via Apple App Attest.

        - `type: optional "attested_device_actor"`

          default: attested_device_actor

        - `external_client_id: string`

        - `kid_hash: string`

        - `ip_address: optional string or null`

        - `user_agent: optional string or null`

    - `claude_chat_id: string`

      Tagged ID of the created conversation, e.g. "claude_chat_01HX...".

    - `id: optional string`

      Unique identifier for the activity e.g. 'activity_abcd1234'

    - `claude_project_id: optional string or null`

      Tagged ID of the project the chat was created in, if any, e.g. "claude_proj_01HX...".

    - `created_at: optional string`

      When this activity occurred.

      format: date-time

    - `organization_id: optional string or null`

      Organization ID this activity is associated with

    - `organization_uuid: optional string or null`

      Organization UUID where the activity occurred. Null when the activity is not tied to an organization (for example, login and logout events or calls to the Compliance API).

  - `ClaudeChatDeleted object`

    A Claude.ai chat conversation was deleted.

    - `type: optional "claude_chat_deleted"`

      default: claude_chat_deleted

    - `actor: APIActor or UserActor or UnauthenticatedUserActor or 9 more`

      - `APIActor object`

        - `type: optional "api_actor"`

          default: api_actor

        - `api_key_id: string`

        - `ip_address: string`

        - `user_agent: string`

      - `UserActor object`

        - `type: optional "user_actor"`

          default: user_actor

        - `email_address: string`

          format: email

        - `ip_address: string`

        - `user_agent: string`

        - `user_id: string`

      - `UnauthenticatedUserActor object`

        - `type: optional "unauthenticated_user_actor"`

          default: unauthenticated_user_actor

        - `ip_address: string`

        - `user_agent: string`

        - `unauthenticated_email_address: optional string or null`

          format: email

      - `AnthropicActor object`

        - `type: optional "anthropic_actor"`

          default: anthropic_actor

        - `email_address: optional string or null`

          format: email

      - `SystemActor object`

        Automated background processing performed by Anthropic systems, acting
        without a user or customer credential.

        - `type: optional "system_actor"`

          default: system_actor

        - `service: optional string or null`

          Name of the automated process that performed the action, when known.

      - `AgentActor object`

        An agent acting under its own identity rather than a user's.

        - `type: optional "agent_actor"`

          default: agent_actor

        - `agent_id: string`

          The agent's ID, such as "cagt_01HX...".

      - `AdminAPIKeyActor object`

        - `type: optional "admin_api_key_actor"`

          default: admin_api_key_actor

        - `admin_api_key_id: string`

        - `ip_address: string`

        - `user_agent: string`

      - `ServiceAccountActor object`

        - `type: optional "service_account_actor"`

          default: service_account_actor

        - `ip_address: string`

        - `service_account_id: string`

        - `user_agent: string`

      - `ScimDirectorySyncActor object`

        - `type: optional "scim_directory_sync_actor"`

          default: scim_directory_sync_actor

        - `directory_id: string`

        - `workos_event_id: string`

        - `idp_connection_type: optional string or null`

      - `FederatedIdentityActor object`

        A federated external workload authenticated via a verified OIDC token.

        Carries the verified issuer, subject, and audience claims from the
        presented JWT.

        - `type: optional "federated_identity_actor"`

          default: federated_identity_actor

        - `issuer: string`

        - `subject: string`

        - `audience: optional array of string`

        - `ip_address: optional string or null`

        - `user_agent: optional string or null`

      - `FederatedActor object`

        An external identity asserted by a trusted provider — a cloud-provider
        gateway or a customer-registered federation issuer — acting without an
        Anthropic-provisioned account or service account.

        - `type: optional "federated_actor"`

          default: federated_actor

        - `provider: Aws or Azure or Gcp or Oidc`

          - `Aws object`

            Asserting party: the AWS account the organization is bound to.

            - `type: optional "aws"`

              default: aws

            - `account_id: string`

            - `signed_principal: string`

              The AWS-signed ARN of the IAM principal that requested the token.

          - `Azure object`

            Asserting party: the Azure subscription the organization is bound to.

            - `type: optional "azure"`

              default: azure

            - `subscription_id: string`

          - `Gcp object`

            Asserting party: the GCP project the organization is bound to.

            - `type: optional "gcp"`

              default: gcp

            - `project_number: string`

          - `Oidc object`

            Asserting party: a customer-registered OIDC federation issuer.

            - `type: optional "oidc"`

              default: oidc

            - `issuer: optional string or null`

              The federation issuer's URL. Null when the presented credential failed verification.

        - `ip_address: optional string or null`

        - `subject: optional string or null`

          The provider's verified identifier for the caller; its form depends on the provider.

        - `user_agent: optional string or null`

      - `AttestedDeviceActor object`

        An attested mobile device authenticated via Apple App Attest.

        - `type: optional "attested_device_actor"`

          default: attested_device_actor

        - `external_client_id: string`

        - `kid_hash: string`

        - `ip_address: optional string or null`

        - `user_agent: optional string or null`

    - `claude_chat_id: string`

      The chat conversation that was deleted, e.g. "claude_chat_01HX...".

    - `id: optional string`

      Unique identifier for the activity e.g. 'activity_abcd1234'

    - `claude_project_id: optional string or null`

      The project the chat belonged to, if any, e.g. "claude_proj_01HX...".

    - `created_at: optional string`

      When this activity occurred.

      format: date-time

    - `organization_id: optional string or null`

      Organization ID this activity is associated with

    - `organization_uuid: optional string or null`

      Organization UUID where the activity occurred. Null when the activity is not tied to an organization (for example, login and logout events or calls to the Compliance API).

  - `ClaudeChatDeletionFailed object`

    A request to delete a Claude.ai chat conversation failed.

    - `type: optional "claude_chat_deletion_failed"`

      default: claude_chat_deletion_failed

    - `actor: APIActor or UserActor or UnauthenticatedUserActor or 9 more`

      - `APIActor object`

        - `type: optional "api_actor"`

          default: api_actor

        - `api_key_id: string`

        - `ip_address: string`

        - `user_agent: string`

      - `UserActor object`

        - `type: optional "user_actor"`

          default: user_actor

        - `email_address: string`

          format: email

        - `ip_address: string`

        - `user_agent: string`

        - `user_id: string`

      - `UnauthenticatedUserActor object`

        - `type: optional "unauthenticated_user_actor"`

          default: unauthenticated_user_actor

        - `ip_address: string`

        - `user_agent: string`

        - `unauthenticated_email_address: optional string or null`

          format: email

      - `AnthropicActor object`

        - `type: optional "anthropic_actor"`

          default: anthropic_actor

        - `email_address: optional string or null`

          format: email

      - `SystemActor object`

        Automated background processing performed by Anthropic systems, acting
        without a user or customer credential.

        - `type: optional "system_actor"`

          default: system_actor

        - `service: optional string or null`

          Name of the automated process that performed the action, when known.

      - `AgentActor object`

        An agent acting under its own identity rather than a user's.

        - `type: optional "agent_actor"`

          default: agent_actor

        - `agent_id: string`

          The agent's ID, such as "cagt_01HX...".

      - `AdminAPIKeyActor object`

        - `type: optional "admin_api_key_actor"`

          default: admin_api_key_actor

        - `admin_api_key_id: string`

        - `ip_address: string`

        - `user_agent: string`

      - `ServiceAccountActor object`

        - `type: optional "service_account_actor"`

          default: service_account_actor

        - `ip_address: string`

        - `service_account_id: string`

        - `user_agent: string`

      - `ScimDirectorySyncActor object`

        - `type: optional "scim_directory_sync_actor"`

          default: scim_directory_sync_actor

        - `directory_id: string`

        - `workos_event_id: string`

        - `idp_connection_type: optional string or null`

      - `FederatedIdentityActor object`

        A federated external workload authenticated via a verified OIDC token.

        Carries the verified issuer, subject, and audience claims from the
        presented JWT.

        - `type: optional "federated_identity_actor"`

          default: federated_identity_actor

        - `issuer: string`

        - `subject: string`

        - `audience: optional array of string`

        - `ip_address: optional string or null`

        - `user_agent: optional string or null`

      - `FederatedActor object`

        An external identity asserted by a trusted provider — a cloud-provider
        gateway or a customer-registered federation issuer — acting without an
        Anthropic-provisioned account or service account.

        - `type: optional "federated_actor"`

          default: federated_actor

        - `provider: Aws or Azure or Gcp or Oidc`

          - `Aws object`

            Asserting party: the AWS account the organization is bound to.

            - `type: optional "aws"`

              default: aws

            - `account_id: string`

            - `signed_principal: string`

              The AWS-signed ARN of the IAM principal that requested the token.

          - `Azure object`

            Asserting party: the Azure subscription the organization is bound to.

            - `type: optional "azure"`

              default: azure

            - `subscription_id: string`

          - `Gcp object`

            Asserting party: the GCP project the organization is bound to.

            - `type: optional "gcp"`

              default: gcp

            - `project_number: string`

          - `Oidc object`

            Asserting party: a customer-registered OIDC federation issuer.

            - `type: optional "oidc"`

              default: oidc

            - `issuer: optional string or null`

              The federation issuer's URL. Null when the presented credential failed verification.

        - `ip_address: optional string or null`

        - `subject: optional string or null`

          The provider's verified identifier for the caller; its form depends on the provider.

        - `user_agent: optional string or null`

      - `AttestedDeviceActor object`

        An attested mobile device authenticated via Apple App Attest.

        - `type: optional "attested_device_actor"`

          default: attested_device_actor

        - `external_client_id: string`

        - `kid_hash: string`

        - `ip_address: optional string or null`

        - `user_agent: optional string or null`

    - `claude_chat_id: string`

      The chat conversation the deletion targeted, e.g. "claude_chat_01HX...".

    - `id: optional string`

      Unique identifier for the activity e.g. 'activity_abcd1234'

    - `created_at: optional string`

      When this activity occurred.

      format: date-time

    - `organization_id: optional string or null`

      Organization ID this activity is associated with

    - `organization_uuid: optional string or null`

      Organization UUID where the activity occurred. Null when the activity is not tied to an organization (for example, login and logout events or calls to the Compliance API).

  - `ClaudeChatSyncSourceCreated object`

    A sync source was connected for syncing external content into Claude chats.

    - `type: optional "claude_chat_sync_source_created"`

      default: claude_chat_sync_source_created

    - `actor: APIActor or UserActor or UnauthenticatedUserActor or 9 more`

      - `APIActor object`

        - `type: optional "api_actor"`

          default: api_actor

        - `api_key_id: string`

        - `ip_address: string`

        - `user_agent: string`

      - `UserActor object`

        - `type: optional "user_actor"`

          default: user_actor

        - `email_address: string`

          format: email

        - `ip_address: string`

        - `user_agent: string`

        - `user_id: string`

      - `UnauthenticatedUserActor object`

        - `type: optional "unauthenticated_user_actor"`

          default: unauthenticated_user_actor

        - `ip_address: string`

        - `user_agent: string`

        - `unauthenticated_email_address: optional string or null`

          format: email

      - `AnthropicActor object`

        - `type: optional "anthropic_actor"`

          default: anthropic_actor

        - `email_address: optional string or null`

          format: email

      - `SystemActor object`

        Automated background processing performed by Anthropic systems, acting
        without a user or customer credential.

        - `type: optional "system_actor"`

          default: system_actor

        - `service: optional string or null`

          Name of the automated process that performed the action, when known.

      - `AgentActor object`

        An agent acting under its own identity rather than a user's.

        - `type: optional "agent_actor"`

          default: agent_actor

        - `agent_id: string`

          The agent's ID, such as "cagt_01HX...".

      - `AdminAPIKeyActor object`

        - `type: optional "admin_api_key_actor"`

          default: admin_api_key_actor

        - `admin_api_key_id: string`

        - `ip_address: string`

        - `user_agent: string`

      - `ServiceAccountActor object`

        - `type: optional "service_account_actor"`

          default: service_account_actor

        - `ip_address: string`

        - `service_account_id: string`

        - `user_agent: string`

      - `ScimDirectorySyncActor object`

        - `type: optional "scim_directory_sync_actor"`

          default: scim_directory_sync_actor

        - `directory_id: string`

        - `workos_event_id: string`

        - `idp_connection_type: optional string or null`

      - `FederatedIdentityActor object`

        A federated external workload authenticated via a verified OIDC token.

        Carries the verified issuer, subject, and audience claims from the
        presented JWT.

        - `type: optional "federated_identity_actor"`

          default: federated_identity_actor

        - `issuer: string`

        - `subject: string`

        - `audience: optional array of string`

        - `ip_address: optional string or null`

        - `user_agent: optional string or null`

      - `FederatedActor object`

        An external identity asserted by a trusted provider — a cloud-provider
        gateway or a customer-registered federation issuer — acting without an
        Anthropic-provisioned account or service account.

        - `type: optional "federated_actor"`

          default: federated_actor

        - `provider: Aws or Azure or Gcp or Oidc`

          - `Aws object`

            Asserting party: the AWS account the organization is bound to.

            - `type: optional "aws"`

              default: aws

            - `account_id: string`

            - `signed_principal: string`

              The AWS-signed ARN of the IAM principal that requested the token.

          - `Azure object`

            Asserting party: the Azure subscription the organization is bound to.

            - `type: optional "azure"`

              default: azure

            - `subscription_id: string`

          - `Gcp object`

            Asserting party: the GCP project the organization is bound to.

            - `type: optional "gcp"`

              default: gcp

            - `project_number: string`

          - `Oidc object`

            Asserting party: a customer-registered OIDC federation issuer.

            - `type: optional "oidc"`

              default: oidc

            - `issuer: optional string or null`

              The federation issuer's URL. Null when the presented credential failed verification.

        - `ip_address: optional string or null`

        - `subject: optional string or null`

          The provider's verified identifier for the caller; its form depends on the provider.

        - `user_agent: optional string or null`

      - `AttestedDeviceActor object`

        An attested mobile device authenticated via Apple App Attest.

        - `type: optional "attested_device_actor"`

          default: attested_device_actor

        - `external_client_id: string`

        - `kid_hash: string`

        - `ip_address: optional string or null`

        - `user_agent: optional string or null`

    - `claude_chat_sync_source_id: string`

      Tagged ID of the chat-scoped sync source that was created.

    - `provider: string`

      The external provider backing the sync source, e.g. `github`, `google_drive`, `outline`, `slack`, `salesforce`, `google_calendar`, `gmail`, `asana`, or `mcp_resources`.

    - `id: optional string`

      Unique identifier for the activity e.g. 'activity_abcd1234'

    - `created_at: optional string`

      When this activity occurred.

      format: date-time

    - `organization_id: optional string or null`

      Organization ID this activity is associated with

    - `organization_uuid: optional string or null`

      Organization UUID where the activity occurred. Null when the activity is not tied to an organization (for example, login and logout events or calls to the Compliance API).

    - `resource_descriptor: optional string or null`

      A short provider-specific identifier for the external resource that was connected, e.g. `owner/repo` for GitHub or a file ID for Google Drive.

  - `ClaudeChatSyncSourceDeleted object`

    A sync source was disconnected from Claude chats.

    - `type: optional "claude_chat_sync_source_deleted"`

      default: claude_chat_sync_source_deleted

    - `actor: APIActor or UserActor or UnauthenticatedUserActor or 9 more`

      - `APIActor object`

        - `type: optional "api_actor"`

          default: api_actor

        - `api_key_id: string`

        - `ip_address: string`

        - `user_agent: string`

      - `UserActor object`

        - `type: optional "user_actor"`

          default: user_actor

        - `email_address: string`

          format: email

        - `ip_address: string`

        - `user_agent: string`

        - `user_id: string`

      - `UnauthenticatedUserActor object`

        - `type: optional "unauthenticated_user_actor"`

          default: unauthenticated_user_actor

        - `ip_address: string`

        - `user_agent: string`

        - `unauthenticated_email_address: optional string or null`

          format: email

      - `AnthropicActor object`

        - `type: optional "anthropic_actor"`

          default: anthropic_actor

        - `email_address: optional string or null`

          format: email

      - `SystemActor object`

        Automated background processing performed by Anthropic systems, acting
        without a user or customer credential.

        - `type: optional "system_actor"`

          default: system_actor

        - `service: optional string or null`

          Name of the automated process that performed the action, when known.

      - `AgentActor object`

        An agent acting under its own identity rather than a user's.

        - `type: optional "agent_actor"`

          default: agent_actor

        - `agent_id: string`

          The agent's ID, such as "cagt_01HX...".

      - `AdminAPIKeyActor object`

        - `type: optional "admin_api_key_actor"`

          default: admin_api_key_actor

        - `admin_api_key_id: string`

        - `ip_address: string`

        - `user_agent: string`

      - `ServiceAccountActor object`

        - `type: optional "service_account_actor"`

          default: service_account_actor

        - `ip_address: string`

        - `service_account_id: string`

        - `user_agent: string`

      - `ScimDirectorySyncActor object`

        - `type: optional "scim_directory_sync_actor"`

          default: scim_directory_sync_actor

        - `directory_id: string`

        - `workos_event_id: string`

        - `idp_connection_type: optional string or null`

      - `FederatedIdentityActor object`

        A federated external workload authenticated via a verified OIDC token.

        Carries the verified issuer, subject, and audience claims from the
        presented JWT.

        - `type: optional "federated_identity_actor"`

          default: federated_identity_actor

        - `issuer: string`

        - `subject: string`

        - `audience: optional array of string`

        - `ip_address: optional string or null`

        - `user_agent: optional string or null`

      - `FederatedActor object`

        An external identity asserted by a trusted provider — a cloud-provider
        gateway or a customer-registered federation issuer — acting without an
        Anthropic-provisioned account or service account.

        - `type: optional "federated_actor"`

          default: federated_actor

        - `provider: Aws or Azure or Gcp or Oidc`

          - `Aws object`

            Asserting party: the AWS account the organization is bound to.

            - `type: optional "aws"`

              default: aws

            - `account_id: string`

            - `signed_principal: string`

              The AWS-signed ARN of the IAM principal that requested the token.

          - `Azure object`

            Asserting party: the Azure subscription the organization is bound to.

            - `type: optional "azure"`

              default: azure

            - `subscription_id: string`

          - `Gcp object`

            Asserting party: the GCP project the organization is bound to.

            - `type: optional "gcp"`

              default: gcp

            - `project_number: string`

          - `Oidc object`

            Asserting party: a customer-registered OIDC federation issuer.

            - `type: optional "oidc"`

              default: oidc

            - `issuer: optional string or null`

              The federation issuer's URL. Null when the presented credential failed verification.

        - `ip_address: optional string or null`

        - `subject: optional string or null`

          The provider's verified identifier for the caller; its form depends on the provider.

        - `user_agent: optional string or null`

      - `AttestedDeviceActor object`

        An attested mobile device authenticated via Apple App Attest.

        - `type: optional "attested_device_actor"`

          default: attested_device_actor

        - `external_client_id: string`

        - `kid_hash: string`

        - `ip_address: optional string or null`

        - `user_agent: optional string or null`

    - `claude_chat_sync_source_id: string`

      Tagged ID of the chat-scoped sync source that was deleted.

    - `provider: string`

      The external provider backing the sync source. Always `unspecified` for deletion events.

    - `id: optional string`

      Unique identifier for the activity e.g. 'activity_abcd1234'

    - `created_at: optional string`

      When this activity occurred.

      format: date-time

    - `organization_id: optional string or null`

      Organization ID this activity is associated with

    - `organization_uuid: optional string or null`

      Organization UUID where the activity occurred. Null when the activity is not tied to an organization (for example, login and logout events or calls to the Compliance API).

  - `ClaudeChatSyncSourceUpdated object`

    A Claude chat sync source's configuration was updated.

    - `type: optional "claude_chat_sync_source_updated"`

      default: claude_chat_sync_source_updated

    - `actor: APIActor or UserActor or UnauthenticatedUserActor or 9 more`

      - `APIActor object`

        - `type: optional "api_actor"`

          default: api_actor

        - `api_key_id: string`

        - `ip_address: string`

        - `user_agent: string`

      - `UserActor object`

        - `type: optional "user_actor"`

          default: user_actor

        - `email_address: string`

          format: email

        - `ip_address: string`

        - `user_agent: string`

        - `user_id: string`

      - `UnauthenticatedUserActor object`

        - `type: optional "unauthenticated_user_actor"`

          default: unauthenticated_user_actor

        - `ip_address: string`

        - `user_agent: string`

        - `unauthenticated_email_address: optional string or null`

          format: email

      - `AnthropicActor object`

        - `type: optional "anthropic_actor"`

          default: anthropic_actor

        - `email_address: optional string or null`

          format: email

      - `SystemActor object`

        Automated background processing performed by Anthropic systems, acting
        without a user or customer credential.

        - `type: optional "system_actor"`

          default: system_actor

        - `service: optional string or null`

          Name of the automated process that performed the action, when known.

      - `AgentActor object`

        An agent acting under its own identity rather than a user's.

        - `type: optional "agent_actor"`

          default: agent_actor

        - `agent_id: string`

          The agent's ID, such as "cagt_01HX...".

      - `AdminAPIKeyActor object`

        - `type: optional "admin_api_key_actor"`

          default: admin_api_key_actor

        - `admin_api_key_id: string`

        - `ip_address: string`

        - `user_agent: string`

      - `ServiceAccountActor object`

        - `type: optional "service_account_actor"`

          default: service_account_actor

        - `ip_address: string`

        - `service_account_id: string`

        - `user_agent: string`

      - `ScimDirectorySyncActor object`

        - `type: optional "scim_directory_sync_actor"`

          default: scim_directory_sync_actor

        - `directory_id: string`

        - `workos_event_id: string`

        - `idp_connection_type: optional string or null`

      - `FederatedIdentityActor object`

        A federated external workload authenticated via a verified OIDC token.

        Carries the verified issuer, subject, and audience claims from the
        presented JWT.

        - `type: optional "federated_identity_actor"`

          default: federated_identity_actor

        - `issuer: string`

        - `subject: string`

        - `audience: optional array of string`

        - `ip_address: optional string or null`

        - `user_agent: optional string or null`

      - `FederatedActor object`

        An external identity asserted by a trusted provider — a cloud-provider
        gateway or a customer-registered federation issuer — acting without an
        Anthropic-provisioned account or service account.

        - `type: optional "federated_actor"`

          default: federated_actor

        - `provider: Aws or Azure or Gcp or Oidc`

          - `Aws object`

            Asserting party: the AWS account the organization is bound to.

            - `type: optional "aws"`

              default: aws

            - `account_id: string`

            - `signed_principal: string`

              The AWS-signed ARN of the IAM principal that requested the token.

          - `Azure object`

            Asserting party: the Azure subscription the organization is bound to.

            - `type: optional "azure"`

              default: azure

            - `subscription_id: string`

          - `Gcp object`

            Asserting party: the GCP project the organization is bound to.

            - `type: optional "gcp"`

              default: gcp

            - `project_number: string`

          - `Oidc object`

            Asserting party: a customer-registered OIDC federation issuer.

            - `type: optional "oidc"`

              default: oidc

            - `issuer: optional string or null`

              The federation issuer's URL. Null when the presented credential failed verification.

        - `ip_address: optional string or null`

        - `subject: optional string or null`

          The provider's verified identifier for the caller; its form depends on the provider.

        - `user_agent: optional string or null`

      - `AttestedDeviceActor object`

        An attested mobile device authenticated via Apple App Attest.

        - `type: optional "attested_device_actor"`

          default: attested_device_actor

        - `external_client_id: string`

        - `kid_hash: string`

        - `ip_address: optional string or null`

        - `user_agent: optional string or null`

    - `claude_chat_sync_source_id: string`

      Tagged ID of the chat-scoped sync source that was updated.

    - `provider: string`

      The external provider backing the sync source, e.g. `github`, `google_drive`, `outline`, `slack`, `salesforce`, `google_calendar`, `gmail`, `asana`, or `mcp_resources`.

    - `id: optional string`

      Unique identifier for the activity e.g. 'activity_abcd1234'

    - `config_changed: optional boolean or null`

      Whether the update changed the stored sync-source configuration, including sync settings such as path filters. False for a re-sync or a metadata-only refresh of the same resource.

    - `created_at: optional string`

      When this activity occurred.

      format: date-time

    - `organization_id: optional string or null`

      Organization ID this activity is associated with

    - `organization_uuid: optional string or null`

      Organization UUID where the activity occurred. Null when the activity is not tied to an organization (for example, login and logout events or calls to the Compliance API).

    - `resource_descriptor: optional string or null`

      A short provider-specific identifier for the external resource after the update, e.g. `owner/repo` for GitHub or a file ID for Google Drive.

  - `ClaudeChatTagsUpdated object`

    The tags on a chat were changed: a value was set or changed for some tag keys, or removed for others.

    - `type: optional "claude_chat_tags_updated"`

      default: claude_chat_tags_updated

    - `actor: APIActor or UserActor or UnauthenticatedUserActor or 9 more`

      - `APIActor object`

        - `type: optional "api_actor"`

          default: api_actor

        - `api_key_id: string`

        - `ip_address: string`

        - `user_agent: string`

      - `UserActor object`

        - `type: optional "user_actor"`

          default: user_actor

        - `email_address: string`

          format: email

        - `ip_address: string`

        - `user_agent: string`

        - `user_id: string`

      - `UnauthenticatedUserActor object`

        - `type: optional "unauthenticated_user_actor"`

          default: unauthenticated_user_actor

        - `ip_address: string`

        - `user_agent: string`

        - `unauthenticated_email_address: optional string or null`

          format: email

      - `AnthropicActor object`

        - `type: optional "anthropic_actor"`

          default: anthropic_actor

        - `email_address: optional string or null`

          format: email

      - `SystemActor object`

        Automated background processing performed by Anthropic systems, acting
        without a user or customer credential.

        - `type: optional "system_actor"`

          default: system_actor

        - `service: optional string or null`

          Name of the automated process that performed the action, when known.

      - `AgentActor object`

        An agent acting under its own identity rather than a user's.

        - `type: optional "agent_actor"`

          default: agent_actor

        - `agent_id: string`

          The agent's ID, such as "cagt_01HX...".

      - `AdminAPIKeyActor object`

        - `type: optional "admin_api_key_actor"`

          default: admin_api_key_actor

        - `admin_api_key_id: string`

        - `ip_address: string`

        - `user_agent: string`

      - `ServiceAccountActor object`

        - `type: optional "service_account_actor"`

          default: service_account_actor

        - `ip_address: string`

        - `service_account_id: string`

        - `user_agent: string`

      - `ScimDirectorySyncActor object`

        - `type: optional "scim_directory_sync_actor"`

          default: scim_directory_sync_actor

        - `directory_id: string`

        - `workos_event_id: string`

        - `idp_connection_type: optional string or null`

      - `FederatedIdentityActor object`

        A federated external workload authenticated via a verified OIDC token.

        Carries the verified issuer, subject, and audience claims from the
        presented JWT.

        - `type: optional "federated_identity_actor"`

          default: federated_identity_actor

        - `issuer: string`

        - `subject: string`

        - `audience: optional array of string`

        - `ip_address: optional string or null`

        - `user_agent: optional string or null`

      - `FederatedActor object`

        An external identity asserted by a trusted provider — a cloud-provider
        gateway or a customer-registered federation issuer — acting without an
        Anthropic-provisioned account or service account.

        - `type: optional "federated_actor"`

          default: federated_actor

        - `provider: Aws or Azure or Gcp or Oidc`

          - `Aws object`

            Asserting party: the AWS account the organization is bound to.

            - `type: optional "aws"`

              default: aws

            - `account_id: string`

            - `signed_principal: string`

              The AWS-signed ARN of the IAM principal that requested the token.

          - `Azure object`

            Asserting party: the Azure subscription the organization is bound to.

            - `type: optional "azure"`

              default: azure

            - `subscription_id: string`

          - `Gcp object`

            Asserting party: the GCP project the organization is bound to.

            - `type: optional "gcp"`

              default: gcp

            - `project_number: string`

          - `Oidc object`

            Asserting party: a customer-registered OIDC federation issuer.

            - `type: optional "oidc"`

              default: oidc

            - `issuer: optional string or null`

              The federation issuer's URL. Null when the presented credential failed verification.

        - `ip_address: optional string or null`

        - `subject: optional string or null`

          The provider's verified identifier for the caller; its form depends on the provider.

        - `user_agent: optional string or null`

      - `AttestedDeviceActor object`

        An attested mobile device authenticated via Apple App Attest.

        - `type: optional "attested_device_actor"`

          default: attested_device_actor

        - `external_client_id: string`

        - `kid_hash: string`

        - `ip_address: optional string or null`

        - `user_agent: optional string or null`

    - `claude_chat_id: string`

      Tagged ID of the chat, e.g. "claude_chat_01HX...".

    - `id: optional string`

      Unique identifier for the activity e.g. 'activity_abcd1234'

    - `created_at: optional string`

      When this activity occurred.

      format: date-time

    - `organization_id: optional string or null`

      Organization ID this activity is associated with

    - `organization_uuid: optional string or null`

      Organization UUID where the activity occurred. Null when the activity is not tied to an organization (for example, login and logout events or calls to the Compliance API).

    - `removed_claude_project_tag_key_ids: optional array of string`

      Tagged IDs of the tag keys whose value was removed from the chat.

    - `set_claude_project_tag_key_ids: optional array of string`

      Tagged IDs of the tag keys whose value on the chat was set or changed.

  - `ClaudeChatUpdated object`

    A chat's metadata, such as its name or model, was updated.

    - `type: optional "claude_chat_updated"`

      default: claude_chat_updated

    - `actor: APIActor or UserActor or UnauthenticatedUserActor or 9 more`

      - `APIActor object`

        - `type: optional "api_actor"`

          default: api_actor

        - `api_key_id: string`

        - `ip_address: string`

        - `user_agent: string`

      - `UserActor object`

        - `type: optional "user_actor"`

          default: user_actor

        - `email_address: string`

          format: email

        - `ip_address: string`

        - `user_agent: string`

        - `user_id: string`

      - `UnauthenticatedUserActor object`

        - `type: optional "unauthenticated_user_actor"`

          default: unauthenticated_user_actor

        - `ip_address: string`

        - `user_agent: string`

        - `unauthenticated_email_address: optional string or null`

          format: email

      - `AnthropicActor object`

        - `type: optional "anthropic_actor"`

          default: anthropic_actor

        - `email_address: optional string or null`

          format: email

      - `SystemActor object`

        Automated background processing performed by Anthropic systems, acting
        without a user or customer credential.

        - `type: optional "system_actor"`

          default: system_actor

        - `service: optional string or null`

          Name of the automated process that performed the action, when known.

      - `AgentActor object`

        An agent acting under its own identity rather than a user's.

        - `type: optional "agent_actor"`

          default: agent_actor

        - `agent_id: string`

          The agent's ID, such as "cagt_01HX...".

      - `AdminAPIKeyActor object`

        - `type: optional "admin_api_key_actor"`

          default: admin_api_key_actor

        - `admin_api_key_id: string`

        - `ip_address: string`

        - `user_agent: string`

      - `ServiceAccountActor object`

        - `type: optional "service_account_actor"`

          default: service_account_actor

        - `ip_address: string`

        - `service_account_id: string`

        - `user_agent: string`

      - `ScimDirectorySyncActor object`

        - `type: optional "scim_directory_sync_actor"`

          default: scim_directory_sync_actor

        - `directory_id: string`

        - `workos_event_id: string`

        - `idp_connection_type: optional string or null`

      - `FederatedIdentityActor object`

        A federated external workload authenticated via a verified OIDC token.

        Carries the verified issuer, subject, and audience claims from the
        presented JWT.

        - `type: optional "federated_identity_actor"`

          default: federated_identity_actor

        - `issuer: string`

        - `subject: string`

        - `audience: optional array of string`

        - `ip_address: optional string or null`

        - `user_agent: optional string or null`

      - `FederatedActor object`

        An external identity asserted by a trusted provider — a cloud-provider
        gateway or a customer-registered federation issuer — acting without an
        Anthropic-provisioned account or service account.

        - `type: optional "federated_actor"`

          default: federated_actor

        - `provider: Aws or Azure or Gcp or Oidc`

          - `Aws object`

            Asserting party: the AWS account the organization is bound to.

            - `type: optional "aws"`

              default: aws

            - `account_id: string`

            - `signed_principal: string`

              The AWS-signed ARN of the IAM principal that requested the token.

          - `Azure object`

            Asserting party: the Azure subscription the organization is bound to.

            - `type: optional "azure"`

              default: azure

            - `subscription_id: string`

          - `Gcp object`

            Asserting party: the GCP project the organization is bound to.

            - `type: optional "gcp"`

              default: gcp

            - `project_number: string`

          - `Oidc object`

            Asserting party: a customer-registered OIDC federation issuer.

            - `type: optional "oidc"`

              default: oidc

            - `issuer: optional string or null`

              The federation issuer's URL. Null when the presented credential failed verification.

        - `ip_address: optional string or null`

        - `subject: optional string or null`

          The provider's verified identifier for the caller; its form depends on the provider.

        - `user_agent: optional string or null`

      - `AttestedDeviceActor object`

        An attested mobile device authenticated via Apple App Attest.

        - `type: optional "attested_device_actor"`

          default: attested_device_actor

        - `external_client_id: string`

        - `kid_hash: string`

        - `ip_address: optional string or null`

        - `user_agent: optional string or null`

    - `claude_chat_id: string`

      Tagged ID of the updated conversation, e.g. "claude_chat_01HX...".

    - `id: optional string`

      Unique identifier for the activity e.g. 'activity_abcd1234'

    - `acted_through: optional "claude_tool" or "unspecified" or null`

      The software known to have made the update on the actor's behalf. `claude_tool`: the chat was renamed through Claude's built-in tool for renaming chats. The actor is then the chat's owner, and the IP address and user agent are placeholders (`0.0.0.0` and `UNKNOWN`). The value does not show whether the owner asked for the new name or approved it. Omitted otherwise; its absence does not show that a person made the update. Values may be added over time.

      - `"claude_tool"`

      - `"unspecified"`

    - `claude_project_id: optional string or null`

      Tagged ID of the project the chat belongs to, if any, e.g. "claude_proj_01HX...".

    - `created_at: optional string`

      When this activity occurred.

      format: date-time

    - `organization_id: optional string or null`

      Organization ID this activity is associated with

    - `organization_uuid: optional string or null`

      Organization UUID where the activity occurred. Null when the activity is not tied to an organization (for example, login and logout events or calls to the Compliance API).

  - `ClaudeChatViewed object`

    A user viewed a Claude.ai chat conversation.

    - `type: optional "claude_chat_viewed"`

      default: claude_chat_viewed

    - `actor: APIActor or UserActor or UnauthenticatedUserActor or 9 more`

      - `APIActor object`

        - `type: optional "api_actor"`

          default: api_actor

        - `api_key_id: string`

        - `ip_address: string`

        - `user_agent: string`

      - `UserActor object`

        - `type: optional "user_actor"`

          default: user_actor

        - `email_address: string`

          format: email

        - `ip_address: string`

        - `user_agent: string`

        - `user_id: string`

      - `UnauthenticatedUserActor object`

        - `type: optional "unauthenticated_user_actor"`

          default: unauthenticated_user_actor

        - `ip_address: string`

        - `user_agent: string`

        - `unauthenticated_email_address: optional string or null`

          format: email

      - `AnthropicActor object`

        - `type: optional "anthropic_actor"`

          default: anthropic_actor

        - `email_address: optional string or null`

          format: email

      - `SystemActor object`

        Automated background processing performed by Anthropic systems, acting
        without a user or customer credential.

        - `type: optional "system_actor"`

          default: system_actor

        - `service: optional string or null`

          Name of the automated process that performed the action, when known.

      - `AgentActor object`

        An agent acting under its own identity rather than a user's.

        - `type: optional "agent_actor"`

          default: agent_actor

        - `agent_id: string`

          The agent's ID, such as "cagt_01HX...".

      - `AdminAPIKeyActor object`

        - `type: optional "admin_api_key_actor"`

          default: admin_api_key_actor

        - `admin_api_key_id: string`

        - `ip_address: string`

        - `user_agent: string`

      - `ServiceAccountActor object`

        - `type: optional "service_account_actor"`

          default: service_account_actor

        - `ip_address: string`

        - `service_account_id: string`

        - `user_agent: string`

      - `ScimDirectorySyncActor object`

        - `type: optional "scim_directory_sync_actor"`

          default: scim_directory_sync_actor

        - `directory_id: string`

        - `workos_event_id: string`

        - `idp_connection_type: optional string or null`

      - `FederatedIdentityActor object`

        A federated external workload authenticated via a verified OIDC token.

        Carries the verified issuer, subject, and audience claims from the
        presented JWT.

        - `type: optional "federated_identity_actor"`

          default: federated_identity_actor

        - `issuer: string`

        - `subject: string`

        - `audience: optional array of string`

        - `ip_address: optional string or null`

        - `user_agent: optional string or null`

      - `FederatedActor object`

        An external identity asserted by a trusted provider — a cloud-provider
        gateway or a customer-registered federation issuer — acting without an
        Anthropic-provisioned account or service account.

        - `type: optional "federated_actor"`

          default: federated_actor

        - `provider: Aws or Azure or Gcp or Oidc`

          - `Aws object`

            Asserting party: the AWS account the organization is bound to.

            - `type: optional "aws"`

              default: aws

            - `account_id: string`

            - `signed_principal: string`

              The AWS-signed ARN of the IAM principal that requested the token.

          - `Azure object`

            Asserting party: the Azure subscription the organization is bound to.

            - `type: optional "azure"`

              default: azure

            - `subscription_id: string`

          - `Gcp object`

            Asserting party: the GCP project the organization is bound to.

            - `type: optional "gcp"`

              default: gcp

            - `project_number: string`

          - `Oidc object`

            Asserting party: a customer-registered OIDC federation issuer.

            - `type: optional "oidc"`

              default: oidc

            - `issuer: optional string or null`

              The federation issuer's URL. Null when the presented credential failed verification.

        - `ip_address: optional string or null`

        - `subject: optional string or null`

          The provider's verified identifier for the caller; its form depends on the provider.

        - `user_agent: optional string or null`

      - `AttestedDeviceActor object`

        An attested mobile device authenticated via Apple App Attest.

        - `type: optional "attested_device_actor"`

          default: attested_device_actor

        - `external_client_id: string`

        - `kid_hash: string`

        - `ip_address: optional string or null`

        - `user_agent: optional string or null`

    - `claude_chat_id: string`

      The chat conversation that was viewed, e.g. "claude_chat_01Ab...".

    - `id: optional string`

      Unique identifier for the activity e.g. 'activity_abcd1234'

    - `claude_project_id: optional string or null`

      The project the chat belongs to, if any, e.g. "claude_proj_01Ab...".

    - `created_at: optional string`

      When this activity occurred.

      format: date-time

    - `organization_id: optional string or null`

      Organization ID this activity is associated with

    - `organization_uuid: optional string or null`

      Organization UUID where the activity occurred. Null when the activity is not tied to an organization (for example, login and logout events or calls to the Compliance API).

  - `ClaudeCodeApprovalsOrgPolicyUpdated object`

    An admin changed the organization policy setting of Claude Approvals for one GitHub organization: whether its policy applies, or which repository holds it.

    - `type: optional "claude_code_approvals_org_policy_updated"`

      default: claude_code_approvals_org_policy_updated

    - `actor: APIActor or UserActor or UnauthenticatedUserActor or 9 more`

      - `APIActor object`

        - `type: optional "api_actor"`

          default: api_actor

        - `api_key_id: string`

        - `ip_address: string`

        - `user_agent: string`

      - `UserActor object`

        - `type: optional "user_actor"`

          default: user_actor

        - `email_address: string`

          format: email

        - `ip_address: string`

        - `user_agent: string`

        - `user_id: string`

      - `UnauthenticatedUserActor object`

        - `type: optional "unauthenticated_user_actor"`

          default: unauthenticated_user_actor

        - `ip_address: string`

        - `user_agent: string`

        - `unauthenticated_email_address: optional string or null`

          format: email

      - `AnthropicActor object`

        - `type: optional "anthropic_actor"`

          default: anthropic_actor

        - `email_address: optional string or null`

          format: email

      - `SystemActor object`

        Automated background processing performed by Anthropic systems, acting
        without a user or customer credential.

        - `type: optional "system_actor"`

          default: system_actor

        - `service: optional string or null`

          Name of the automated process that performed the action, when known.

      - `AgentActor object`

        An agent acting under its own identity rather than a user's.

        - `type: optional "agent_actor"`

          default: agent_actor

        - `agent_id: string`

          The agent's ID, such as "cagt_01HX...".

      - `AdminAPIKeyActor object`

        - `type: optional "admin_api_key_actor"`

          default: admin_api_key_actor

        - `admin_api_key_id: string`

        - `ip_address: string`

        - `user_agent: string`

      - `ServiceAccountActor object`

        - `type: optional "service_account_actor"`

          default: service_account_actor

        - `ip_address: string`

        - `service_account_id: string`

        - `user_agent: string`

      - `ScimDirectorySyncActor object`

        - `type: optional "scim_directory_sync_actor"`

          default: scim_directory_sync_actor

        - `directory_id: string`

        - `workos_event_id: string`

        - `idp_connection_type: optional string or null`

      - `FederatedIdentityActor object`

        A federated external workload authenticated via a verified OIDC token.

        Carries the verified issuer, subject, and audience claims from the
        presented JWT.

        - `type: optional "federated_identity_actor"`

          default: federated_identity_actor

        - `issuer: string`

        - `subject: string`

        - `audience: optional array of string`

        - `ip_address: optional string or null`

        - `user_agent: optional string or null`

      - `FederatedActor object`

        An external identity asserted by a trusted provider — a cloud-provider
        gateway or a customer-registered federation issuer — acting without an
        Anthropic-provisioned account or service account.

        - `type: optional "federated_actor"`

          default: federated_actor

        - `provider: Aws or Azure or Gcp or Oidc`

          - `Aws object`

            Asserting party: the AWS account the organization is bound to.

            - `type: optional "aws"`

              default: aws

            - `account_id: string`

            - `signed_principal: string`

              The AWS-signed ARN of the IAM principal that requested the token.

          - `Azure object`

            Asserting party: the Azure subscription the organization is bound to.

            - `type: optional "azure"`

              default: azure

            - `subscription_id: string`

          - `Gcp object`

            Asserting party: the GCP project the organization is bound to.

            - `type: optional "gcp"`

              default: gcp

            - `project_number: string`

          - `Oidc object`

            Asserting party: a customer-registered OIDC federation issuer.

            - `type: optional "oidc"`

              default: oidc

            - `issuer: optional string or null`

              The federation issuer's URL. Null when the presented credential failed verification.

        - `ip_address: optional string or null`

        - `subject: optional string or null`

          The provider's verified identifier for the caller; its form depends on the provider.

        - `user_agent: optional string or null`

      - `AttestedDeviceActor object`

        An attested mobile device authenticated via Apple App Attest.

        - `type: optional "attested_device_actor"`

          default: attested_device_actor

        - `external_client_id: string`

        - `kid_hash: string`

        - `ip_address: optional string or null`

        - `user_agent: optional string or null`

    - `enabled: boolean`

      Whether the policy applies after the update.

    - `github_account_id: number`

      Numeric GitHub ID of the GitHub organization that the policy applies to.

    - `id: optional string`

      Unique identifier for the activity e.g. 'activity_abcd1234'

    - `created_at: optional string`

      When this activity occurred.

      format: date-time

    - `ghe_configuration_id: optional number or null`

      ID of the GitHub Enterprise Server configuration that the GitHub organization is on. Null for github.com.

    - `github_repository_id: optional number or null`

      Numeric GitHub ID of the repository that holds the policy after the update. Null for the GitHub organization's own `claude-config`.

    - `organization_id: optional string or null`

      Organization ID this activity is associated with

    - `organization_uuid: optional string or null`

      Organization UUID where the activity occurred. Null when the activity is not tied to an organization (for example, login and logout events or calls to the Compliance API).

    - `repository_ghe_configuration_id: optional number or null`

      ID of the GitHub Enterprise Server configuration that the repository is on. Null for github.com, and where `github_repository_id` is null.

  - `ClaudeCodeApprovalsOrgSettingsUpdated object`

    Claude Approvals was set to on or off for the whole Claude organization. When the actor is a person, that person set it in the organization's settings. With a `system_actor`, a policy file in one of the organization's repositories turned it on. With an `anthropic_actor`, Anthropic staff turned it off. These last two happen only where the organization had no saved value.

    - `type: optional "claude_code_approvals_org_settings_updated"`

      default: claude_code_approvals_org_settings_updated

    - `actor: APIActor or UserActor or UnauthenticatedUserActor or 9 more`

      - `APIActor object`

        - `type: optional "api_actor"`

          default: api_actor

        - `api_key_id: string`

        - `ip_address: string`

        - `user_agent: string`

      - `UserActor object`

        - `type: optional "user_actor"`

          default: user_actor

        - `email_address: string`

          format: email

        - `ip_address: string`

        - `user_agent: string`

        - `user_id: string`

      - `UnauthenticatedUserActor object`

        - `type: optional "unauthenticated_user_actor"`

          default: unauthenticated_user_actor

        - `ip_address: string`

        - `user_agent: string`

        - `unauthenticated_email_address: optional string or null`

          format: email

      - `AnthropicActor object`

        - `type: optional "anthropic_actor"`

          default: anthropic_actor

        - `email_address: optional string or null`

          format: email

      - `SystemActor object`

        Automated background processing performed by Anthropic systems, acting
        without a user or customer credential.

        - `type: optional "system_actor"`

          default: system_actor

        - `service: optional string or null`

          Name of the automated process that performed the action, when known.

      - `AgentActor object`

        An agent acting under its own identity rather than a user's.

        - `type: optional "agent_actor"`

          default: agent_actor

        - `agent_id: string`

          The agent's ID, such as "cagt_01HX...".

      - `AdminAPIKeyActor object`

        - `type: optional "admin_api_key_actor"`

          default: admin_api_key_actor

        - `admin_api_key_id: string`

        - `ip_address: string`

        - `user_agent: string`

      - `ServiceAccountActor object`

        - `type: optional "service_account_actor"`

          default: service_account_actor

        - `ip_address: string`

        - `service_account_id: string`

        - `user_agent: string`

      - `ScimDirectorySyncActor object`

        - `type: optional "scim_directory_sync_actor"`

          default: scim_directory_sync_actor

        - `directory_id: string`

        - `workos_event_id: string`

        - `idp_connection_type: optional string or null`

      - `FederatedIdentityActor object`

        A federated external workload authenticated via a verified OIDC token.

        Carries the verified issuer, subject, and audience claims from the
        presented JWT.

        - `type: optional "federated_identity_actor"`

          default: federated_identity_actor

        - `issuer: string`

        - `subject: string`

        - `audience: optional array of string`

        - `ip_address: optional string or null`

        - `user_agent: optional string or null`

      - `FederatedActor object`

        An external identity asserted by a trusted provider — a cloud-provider
        gateway or a customer-registered federation issuer — acting without an
        Anthropic-provisioned account or service account.

        - `type: optional "federated_actor"`

          default: federated_actor

        - `provider: Aws or Azure or Gcp or Oidc`

          - `Aws object`

            Asserting party: the AWS account the organization is bound to.

            - `type: optional "aws"`

              default: aws

            - `account_id: string`

            - `signed_principal: string`

              The AWS-signed ARN of the IAM principal that requested the token.

          - `Azure object`

            Asserting party: the Azure subscription the organization is bound to.

            - `type: optional "azure"`

              default: azure

            - `subscription_id: string`

          - `Gcp object`

            Asserting party: the GCP project the organization is bound to.

            - `type: optional "gcp"`

              default: gcp

            - `project_number: string`

          - `Oidc object`

            Asserting party: a customer-registered OIDC federation issuer.

            - `type: optional "oidc"`

              default: oidc

            - `issuer: optional string or null`

              The federation issuer's URL. Null when the presented credential failed verification.

        - `ip_address: optional string or null`

        - `subject: optional string or null`

          The provider's verified identifier for the caller; its form depends on the provider.

        - `user_agent: optional string or null`

      - `AttestedDeviceActor object`

        An attested mobile device authenticated via Apple App Attest.

        - `type: optional "attested_device_actor"`

          default: attested_device_actor

        - `external_client_id: string`

        - `kid_hash: string`

        - `ip_address: optional string or null`

        - `user_agent: optional string or null`

    - `enabled: boolean`

      True when the organization allows Claude Approvals: it can run in repositories that have a policy file, unless it is turned off for the repository or its GitHub organization. False when it is blocked for the whole Claude organization; a policy file merged later doesn't turn it on.

    - `id: optional string`

      Unique identifier for the activity e.g. 'activity_abcd1234'

    - `created_at: optional string`

      When this activity occurred.

      format: date-time

    - `organization_id: optional string or null`

      Organization ID this activity is associated with

    - `organization_uuid: optional string or null`

      Organization UUID where the activity occurred. Null when the activity is not tied to an organization (for example, login and logout events or calls to the Compliance API).

  - `ClaudeCodeCredentialRevoked object`

    A Claude Code credential (runner pool key, agent proxy key, runner token, or session token) was revoked. The credential itself is never recorded.

    - `type: optional "claude_code_credential_revoked"`

      default: claude_code_credential_revoked

    - `actor: APIActor or UserActor or UnauthenticatedUserActor or 9 more`

      - `APIActor object`

        - `type: optional "api_actor"`

          default: api_actor

        - `api_key_id: string`

        - `ip_address: string`

        - `user_agent: string`

      - `UserActor object`

        - `type: optional "user_actor"`

          default: user_actor

        - `email_address: string`

          format: email

        - `ip_address: string`

        - `user_agent: string`

        - `user_id: string`

      - `UnauthenticatedUserActor object`

        - `type: optional "unauthenticated_user_actor"`

          default: unauthenticated_user_actor

        - `ip_address: string`

        - `user_agent: string`

        - `unauthenticated_email_address: optional string or null`

          format: email

      - `AnthropicActor object`

        - `type: optional "anthropic_actor"`

          default: anthropic_actor

        - `email_address: optional string or null`

          format: email

      - `SystemActor object`

        Automated background processing performed by Anthropic systems, acting
        without a user or customer credential.

        - `type: optional "system_actor"`

          default: system_actor

        - `service: optional string or null`

          Name of the automated process that performed the action, when known.

      - `AgentActor object`

        An agent acting under its own identity rather than a user's.

        - `type: optional "agent_actor"`

          default: agent_actor

        - `agent_id: string`

          The agent's ID, such as "cagt_01HX...".

      - `AdminAPIKeyActor object`

        - `type: optional "admin_api_key_actor"`

          default: admin_api_key_actor

        - `admin_api_key_id: string`

        - `ip_address: string`

        - `user_agent: string`

      - `ServiceAccountActor object`

        - `type: optional "service_account_actor"`

          default: service_account_actor

        - `ip_address: string`

        - `service_account_id: string`

        - `user_agent: string`

      - `ScimDirectorySyncActor object`

        - `type: optional "scim_directory_sync_actor"`

          default: scim_directory_sync_actor

        - `directory_id: string`

        - `workos_event_id: string`

        - `idp_connection_type: optional string or null`

      - `FederatedIdentityActor object`

        A federated external workload authenticated via a verified OIDC token.

        Carries the verified issuer, subject, and audience claims from the
        presented JWT.

        - `type: optional "federated_identity_actor"`

          default: federated_identity_actor

        - `issuer: string`

        - `subject: string`

        - `audience: optional array of string`

        - `ip_address: optional string or null`

        - `user_agent: optional string or null`

      - `FederatedActor object`

        An external identity asserted by a trusted provider — a cloud-provider
        gateway or a customer-registered federation issuer — acting without an
        Anthropic-provisioned account or service account.

        - `type: optional "federated_actor"`

          default: federated_actor

        - `provider: Aws or Azure or Gcp or Oidc`

          - `Aws object`

            Asserting party: the AWS account the organization is bound to.

            - `type: optional "aws"`

              default: aws

            - `account_id: string`

            - `signed_principal: string`

              The AWS-signed ARN of the IAM principal that requested the token.

          - `Azure object`

            Asserting party: the Azure subscription the organization is bound to.

            - `type: optional "azure"`

              default: azure

            - `subscription_id: string`

          - `Gcp object`

            Asserting party: the GCP project the organization is bound to.

            - `type: optional "gcp"`

              default: gcp

            - `project_number: string`

          - `Oidc object`

            Asserting party: a customer-registered OIDC federation issuer.

            - `type: optional "oidc"`

              default: oidc

            - `issuer: optional string or null`

              The federation issuer's URL. Null when the presented credential failed verification.

        - `ip_address: optional string or null`

        - `subject: optional string or null`

          The provider's verified identifier for the caller; its form depends on the provider.

        - `user_agent: optional string or null`

      - `AttestedDeviceActor object`

        An attested mobile device authenticated via Apple App Attest.

        - `type: optional "attested_device_actor"`

          default: attested_device_actor

        - `external_client_id: string`

        - `kid_hash: string`

        - `ip_address: optional string or null`

        - `user_agent: optional string or null`

    - `credential_type: "agent_proxy_key" or "runner_pool_key" or "runner_token" or 2 more`

      The kind of credential the revoked target identifies, when known. Subject-targeted revocations cascade to every credential delegated from the target regardless of kind; this field describes the target itself, not the full set of credentials the cascade reached. For a revocation submitted as a pasted credential the kind is best-effort and may be inaccurate; the recorded jti and the revocation itself are unaffected.

      - `"agent_proxy_key"`

      - `"runner_pool_key"`

      - `"runner_token"`

      - `"session_token"`

      - `"unspecified"`

    - `id: optional string`

      Unique identifier for the activity e.g. 'activity_abcd1234'

    - `agent_id: optional string or null`

      The agent identity whose Claude Code credentials were revoked, when revocation targeted every session created by an agent identity, e.g. "cagt_01HX...".

    - `created_at: optional string`

      When this activity occurred.

      format: date-time

    - `delegating_jti: optional string or null`

      The credential identifier whose delegated credentials were revoked (a chain revoke): every credential delegated from this one was revoked, but the credential itself was not. Distinct from `jti`, which records a revocation of the credential itself and its delegates.

    - `jti: optional string or null`

      The unique identifier of the revoked credential, recorded in its canonical form. Revoking a runner pool key also revokes every runner and session token delegated from it. A revocation submitted as a pasted credential is recorded by that credential's identifier.

    - `organization_id: optional string or null`

      Organization ID this activity is associated with

    - `organization_uuid: optional string or null`

      Organization UUID where the activity occurred. Null when the activity is not tied to an organization (for example, login and logout events or calls to the Compliance API).

    - `runner_id: optional string or null`

      The runner whose credentials were revoked, when revocation targeted every credential delegated from the runner, e.g. "ccrunner_01HX...".

    - `runner_pool_id: optional string or null`

      The runner pool whose credentials were revoked, when revocation targeted every credential delegated from the pool, e.g. "ccpool_01HX...".

    - `session_id: optional string or null`

      The session whose credentials were revoked, when revocation targeted every credential delegated from the session, e.g. "cse_01HX...".

    - `user_id: optional string or null`

      The user whose Claude Code credentials were revoked, when revocation targeted every credential minted for a user. Carries the user's tagged account ID, e.g. "user_01HX..." — the only form the revocation API accepts, so the field joins against other activities' account identifiers and never carries an email.

  - `ClaudeCodeReviewConfigUpdated object`

    Claude Code Review configuration was enabled/disabled for an org.

    - `type: optional "claude_code_review_config_updated"`

      default: claude_code_review_config_updated

    - `actor: APIActor or UserActor or UnauthenticatedUserActor or 9 more`

      - `APIActor object`

        - `type: optional "api_actor"`

          default: api_actor

        - `api_key_id: string`

        - `ip_address: string`

        - `user_agent: string`

      - `UserActor object`

        - `type: optional "user_actor"`

          default: user_actor

        - `email_address: string`

          format: email

        - `ip_address: string`

        - `user_agent: string`

        - `user_id: string`

      - `UnauthenticatedUserActor object`

        - `type: optional "unauthenticated_user_actor"`

          default: unauthenticated_user_actor

        - `ip_address: string`

        - `user_agent: string`

        - `unauthenticated_email_address: optional string or null`

          format: email

      - `AnthropicActor object`

        - `type: optional "anthropic_actor"`

          default: anthropic_actor

        - `email_address: optional string or null`

          format: email

      - `SystemActor object`

        Automated background processing performed by Anthropic systems, acting
        without a user or customer credential.

        - `type: optional "system_actor"`

          default: system_actor

        - `service: optional string or null`

          Name of the automated process that performed the action, when known.

      - `AgentActor object`

        An agent acting under its own identity rather than a user's.

        - `type: optional "agent_actor"`

          default: agent_actor

        - `agent_id: string`

          The agent's ID, such as "cagt_01HX...".

      - `AdminAPIKeyActor object`

        - `type: optional "admin_api_key_actor"`

          default: admin_api_key_actor

        - `admin_api_key_id: string`

        - `ip_address: string`

        - `user_agent: string`

      - `ServiceAccountActor object`

        - `type: optional "service_account_actor"`

          default: service_account_actor

        - `ip_address: string`

        - `service_account_id: string`

        - `user_agent: string`

      - `ScimDirectorySyncActor object`

        - `type: optional "scim_directory_sync_actor"`

          default: scim_directory_sync_actor

        - `directory_id: string`

        - `workos_event_id: string`

        - `idp_connection_type: optional string or null`

      - `FederatedIdentityActor object`

        A federated external workload authenticated via a verified OIDC token.

        Carries the verified issuer, subject, and audience claims from the
        presented JWT.

        - `type: optional "federated_identity_actor"`

          default: federated_identity_actor

        - `issuer: string`

        - `subject: string`

        - `audience: optional array of string`

        - `ip_address: optional string or null`

        - `user_agent: optional string or null`

      - `FederatedActor object`

        An external identity asserted by a trusted provider — a cloud-provider
        gateway or a customer-registered federation issuer — acting without an
        Anthropic-provisioned account or service account.

        - `type: optional "federated_actor"`

          default: federated_actor

        - `provider: Aws or Azure or Gcp or Oidc`

          - `Aws object`

            Asserting party: the AWS account the organization is bound to.

            - `type: optional "aws"`

              default: aws

            - `account_id: string`

            - `signed_principal: string`

              The AWS-signed ARN of the IAM principal that requested the token.

          - `Azure object`

            Asserting party: the Azure subscription the organization is bound to.

            - `type: optional "azure"`

              default: azure

            - `subscription_id: string`

          - `Gcp object`

            Asserting party: the GCP project the organization is bound to.

            - `type: optional "gcp"`

              default: gcp

            - `project_number: string`

          - `Oidc object`

            Asserting party: a customer-registered OIDC federation issuer.

            - `type: optional "oidc"`

              default: oidc

            - `issuer: optional string or null`

              The federation issuer's URL. Null when the presented credential failed verification.

        - `ip_address: optional string or null`

        - `subject: optional string or null`

          The provider's verified identifier for the caller; its form depends on the provider.

        - `user_agent: optional string or null`

      - `AttestedDeviceActor object`

        An attested mobile device authenticated via Apple App Attest.

        - `type: optional "attested_device_actor"`

          default: attested_device_actor

        - `external_client_id: string`

        - `kid_hash: string`

        - `ip_address: optional string or null`

        - `user_agent: optional string or null`

    - `enabled: boolean`

      Whether code review is now enabled

    - `id: optional string`

      Unique identifier for the activity e.g. 'activity_abcd1234'

    - `created_at: optional string`

      When this activity occurred.

      format: date-time

    - `environment_id: optional string or null`

      Environment used for code review

    - `model: optional string or null`

      Model configured for code review

    - `organization_id: optional string or null`

      Organization ID this activity is associated with

    - `organization_uuid: optional string or null`

      Organization UUID where the activity occurred. Null when the activity is not tied to an organization (for example, login and logout events or calls to the Compliance API).

    - `per_review_limit_usd: optional string or null`

      Per-review spend limit in USD

    - `previous_enabled: optional boolean or null`

      Whether code review was enabled before the change. Absent when no configuration existed before this update.

    - `previous_environment_id: optional string or null`

      Environment used for code review before the change. Absent when no configuration existed before this update or no environment was set.

    - `previous_model: optional string or null`

      Model configured for code review before the change. Absent when no configuration existed before this update or no model was set.

    - `previous_per_review_limit_usd: optional string or null`

      Per-review spend limit in USD before the change. Absent when no configuration existed before this update or no limit was set.

    - `previous_repo_monthly_limit_usd_cents: optional number or null`

      Default monthly Code Review spend limit before the change, in US cents. It applied to each repository that didn't have its own limit. Absent when a default wasn't set.

    - `previous_review_level: optional string or null`

      Review level set for the organization's code reviews before the change: "low" (Quick), "medium" (Standard) or "high" (Deep). Absent when no configuration existed before this update or no level was set.

    - `previous_show_tips: optional boolean or null`

      Whether tip-style pull-request comments were enabled before the change. Absent when no configuration existed before this update.

    - `previous_verification_enabled: optional boolean or null`

      Whether the verification stage of code review was enabled for the organization before the change. Absent when no configuration existed before this update or no preference was set.

    - `repo_monthly_limit_usd_cents: optional number or null`

      Default monthly Code Review spend limit after the change, in US cents. It applies to each repository that doesn't have its own limit. Absent when a default isn't set.

    - `review_level: optional string or null`

      Review level now set for the organization's code reviews: "low" (Quick), "medium" (Standard) or "high" (Deep). Repositories without their own level use this one. Absent when no level is set; the default level, Standard, then applies.

    - `show_tips: optional boolean or null`

      Whether tip-style pull-request comments are now enabled

    - `verification_enabled: optional boolean or null`

      Whether the verification stage of code review is now enabled for the organization. Absent when the organization has not set a preference and the default applies.

  - `ClaudeCodeReviewPromoEnrolled object`

    An organization admin enrolled the organization in a Claude Code Review promotion, for example by claiming promotional credits.

    - `type: optional "claude_code_review_promo_enrolled"`

      default: claude_code_review_promo_enrolled

    - `actor: APIActor or UserActor or UnauthenticatedUserActor or 9 more`

      - `APIActor object`

        - `type: optional "api_actor"`

          default: api_actor

        - `api_key_id: string`

        - `ip_address: string`

        - `user_agent: string`

      - `UserActor object`

        - `type: optional "user_actor"`

          default: user_actor

        - `email_address: string`

          format: email

        - `ip_address: string`

        - `user_agent: string`

        - `user_id: string`

      - `UnauthenticatedUserActor object`

        - `type: optional "unauthenticated_user_actor"`

          default: unauthenticated_user_actor

        - `ip_address: string`

        - `user_agent: string`

        - `unauthenticated_email_address: optional string or null`

          format: email

      - `AnthropicActor object`

        - `type: optional "anthropic_actor"`

          default: anthropic_actor

        - `email_address: optional string or null`

          format: email

      - `SystemActor object`

        Automated background processing performed by Anthropic systems, acting
        without a user or customer credential.

        - `type: optional "system_actor"`

          default: system_actor

        - `service: optional string or null`

          Name of the automated process that performed the action, when known.

      - `AgentActor object`

        An agent acting under its own identity rather than a user's.

        - `type: optional "agent_actor"`

          default: agent_actor

        - `agent_id: string`

          The agent's ID, such as "cagt_01HX...".

      - `AdminAPIKeyActor object`

        - `type: optional "admin_api_key_actor"`

          default: admin_api_key_actor

        - `admin_api_key_id: string`

        - `ip_address: string`

        - `user_agent: string`

      - `ServiceAccountActor object`

        - `type: optional "service_account_actor"`

          default: service_account_actor

        - `ip_address: string`

        - `service_account_id: string`

        - `user_agent: string`

      - `ScimDirectorySyncActor object`

        - `type: optional "scim_directory_sync_actor"`

          default: scim_directory_sync_actor

        - `directory_id: string`

        - `workos_event_id: string`

        - `idp_connection_type: optional string or null`

      - `FederatedIdentityActor object`

        A federated external workload authenticated via a verified OIDC token.

        Carries the verified issuer, subject, and audience claims from the
        presented JWT.

        - `type: optional "federated_identity_actor"`

          default: federated_identity_actor

        - `issuer: string`

        - `subject: string`

        - `audience: optional array of string`

        - `ip_address: optional string or null`

        - `user_agent: optional string or null`

      - `FederatedActor object`

        An external identity asserted by a trusted provider — a cloud-provider
        gateway or a customer-registered federation issuer — acting without an
        Anthropic-provisioned account or service account.

        - `type: optional "federated_actor"`

          default: federated_actor

        - `provider: Aws or Azure or Gcp or Oidc`

          - `Aws object`

            Asserting party: the AWS account the organization is bound to.

            - `type: optional "aws"`

              default: aws

            - `account_id: string`

            - `signed_principal: string`

              The AWS-signed ARN of the IAM principal that requested the token.

          - `Azure object`

            Asserting party: the Azure subscription the organization is bound to.

            - `type: optional "azure"`

              default: azure

            - `subscription_id: string`

          - `Gcp object`

            Asserting party: the GCP project the organization is bound to.

            - `type: optional "gcp"`

              default: gcp

            - `project_number: string`

          - `Oidc object`

            Asserting party: a customer-registered OIDC federation issuer.

            - `type: optional "oidc"`

              default: oidc

            - `issuer: optional string or null`

              The federation issuer's URL. Null when the presented credential failed verification.

        - `ip_address: optional string or null`

        - `subject: optional string or null`

          The provider's verified identifier for the caller; its form depends on the provider.

        - `user_agent: optional string or null`

      - `AttestedDeviceActor object`

        An attested mobile device authenticated via Apple App Attest.

        - `type: optional "attested_device_actor"`

          default: attested_device_actor

        - `external_client_id: string`

        - `kid_hash: string`

        - `ip_address: optional string or null`

        - `user_agent: optional string or null`

    - `promo_id: string`

      Identifier of the promotion the organization enrolled in.

    - `id: optional string`

      Unique identifier for the activity e.g. 'activity_abcd1234'

    - `created_at: optional string`

      When this activity occurred.

      format: date-time

    - `expires_at: optional string or null`

      When the organization's promotional access or credits expire.

      format: date-time

    - `organization_id: optional string or null`

      Organization ID this activity is associated with

    - `organization_uuid: optional string or null`

      Organization UUID where the activity occurred. Null when the activity is not tied to an organization (for example, login and logout events or calls to the Compliance API).

  - `ClaudeCodeReviewRepositoryAdded object`

    A repository was added to org-level Claude Code Review configuration.

    - `type: optional "claude_code_review_repository_added"`

      default: claude_code_review_repository_added

    - `actor: APIActor or UserActor or UnauthenticatedUserActor or 9 more`

      - `APIActor object`

        - `type: optional "api_actor"`

          default: api_actor

        - `api_key_id: string`

        - `ip_address: string`

        - `user_agent: string`

      - `UserActor object`

        - `type: optional "user_actor"`

          default: user_actor

        - `email_address: string`

          format: email

        - `ip_address: string`

        - `user_agent: string`

        - `user_id: string`

      - `UnauthenticatedUserActor object`

        - `type: optional "unauthenticated_user_actor"`

          default: unauthenticated_user_actor

        - `ip_address: string`

        - `user_agent: string`

        - `unauthenticated_email_address: optional string or null`

          format: email

      - `AnthropicActor object`

        - `type: optional "anthropic_actor"`

          default: anthropic_actor

        - `email_address: optional string or null`

          format: email

      - `SystemActor object`

        Automated background processing performed by Anthropic systems, acting
        without a user or customer credential.

        - `type: optional "system_actor"`

          default: system_actor

        - `service: optional string or null`

          Name of the automated process that performed the action, when known.

      - `AgentActor object`

        An agent acting under its own identity rather than a user's.

        - `type: optional "agent_actor"`

          default: agent_actor

        - `agent_id: string`

          The agent's ID, such as "cagt_01HX...".

      - `AdminAPIKeyActor object`

        - `type: optional "admin_api_key_actor"`

          default: admin_api_key_actor

        - `admin_api_key_id: string`

        - `ip_address: string`

        - `user_agent: string`

      - `ServiceAccountActor object`

        - `type: optional "service_account_actor"`

          default: service_account_actor

        - `ip_address: string`

        - `service_account_id: string`

        - `user_agent: string`

      - `ScimDirectorySyncActor object`

        - `type: optional "scim_directory_sync_actor"`

          default: scim_directory_sync_actor

        - `directory_id: string`

        - `workos_event_id: string`

        - `idp_connection_type: optional string or null`

      - `FederatedIdentityActor object`

        A federated external workload authenticated via a verified OIDC token.

        Carries the verified issuer, subject, and audience claims from the
        presented JWT.

        - `type: optional "federated_identity_actor"`

          default: federated_identity_actor

        - `issuer: string`

        - `subject: string`

        - `audience: optional array of string`

        - `ip_address: optional string or null`

        - `user_agent: optional string or null`

      - `FederatedActor object`

        An external identity asserted by a trusted provider — a cloud-provider
        gateway or a customer-registered federation issuer — acting without an
        Anthropic-provisioned account or service account.

        - `type: optional "federated_actor"`

          default: federated_actor

        - `provider: Aws or Azure or Gcp or Oidc`

          - `Aws object`

            Asserting party: the AWS account the organization is bound to.

            - `type: optional "aws"`

              default: aws

            - `account_id: string`

            - `signed_principal: string`

              The AWS-signed ARN of the IAM principal that requested the token.

          - `Azure object`

            Asserting party: the Azure subscription the organization is bound to.

            - `type: optional "azure"`

              default: azure

            - `subscription_id: string`

          - `Gcp object`

            Asserting party: the GCP project the organization is bound to.

            - `type: optional "gcp"`

              default: gcp

            - `project_number: string`

          - `Oidc object`

            Asserting party: a customer-registered OIDC federation issuer.

            - `type: optional "oidc"`

              default: oidc

            - `issuer: optional string or null`

              The federation issuer's URL. Null when the presented credential failed verification.

        - `ip_address: optional string or null`

        - `subject: optional string or null`

          The provider's verified identifier for the caller; its form depends on the provider.

        - `user_agent: optional string or null`

      - `AttestedDeviceActor object`

        An attested mobile device authenticated via Apple App Attest.

        - `type: optional "attested_device_actor"`

          default: attested_device_actor

        - `external_client_id: string`

        - `kid_hash: string`

        - `ip_address: optional string or null`

        - `user_agent: optional string or null`

    - `config_id: string`

      ID of the repository configuration

    - `repo_name: string`

      Repository name

    - `repo_owner: string`

      Repository owner (GitHub org/user)

    - `trigger_mode: string`

      When code review is triggered

    - `id: optional string`

      Unique identifier for the activity e.g. 'activity_abcd1234'

    - `created_at: optional string`

      When this activity occurred.

      format: date-time

    - `organization_id: optional string or null`

      Organization ID this activity is associated with

    - `organization_uuid: optional string or null`

      Organization UUID where the activity occurred. Null when the activity is not tied to an organization (for example, login and logout events or calls to the Compliance API).

  - `ClaudeCodeReviewRepositoryRemoved object`

    A repository was removed from org-level Claude Code Review configuration.

    - `type: optional "claude_code_review_repository_removed"`

      default: claude_code_review_repository_removed

    - `actor: APIActor or UserActor or UnauthenticatedUserActor or 9 more`

      - `APIActor object`

        - `type: optional "api_actor"`

          default: api_actor

        - `api_key_id: string`

        - `ip_address: string`

        - `user_agent: string`

      - `UserActor object`

        - `type: optional "user_actor"`

          default: user_actor

        - `email_address: string`

          format: email

        - `ip_address: string`

        - `user_agent: string`

        - `user_id: string`

      - `UnauthenticatedUserActor object`

        - `type: optional "unauthenticated_user_actor"`

          default: unauthenticated_user_actor

        - `ip_address: string`

        - `user_agent: string`

        - `unauthenticated_email_address: optional string or null`

          format: email

      - `AnthropicActor object`

        - `type: optional "anthropic_actor"`

          default: anthropic_actor

        - `email_address: optional string or null`

          format: email

      - `SystemActor object`

        Automated background processing performed by Anthropic systems, acting
        without a user or customer credential.

        - `type: optional "system_actor"`

          default: system_actor

        - `service: optional string or null`

          Name of the automated process that performed the action, when known.

      - `AgentActor object`

        An agent acting under its own identity rather than a user's.

        - `type: optional "agent_actor"`

          default: agent_actor

        - `agent_id: string`

          The agent's ID, such as "cagt_01HX...".

      - `AdminAPIKeyActor object`

        - `type: optional "admin_api_key_actor"`

          default: admin_api_key_actor

        - `admin_api_key_id: string`

        - `ip_address: string`

        - `user_agent: string`

      - `ServiceAccountActor object`

        - `type: optional "service_account_actor"`

          default: service_account_actor

        - `ip_address: string`

        - `service_account_id: string`

        - `user_agent: string`

      - `ScimDirectorySyncActor object`

        - `type: optional "scim_directory_sync_actor"`

          default: scim_directory_sync_actor

        - `directory_id: string`

        - `workos_event_id: string`

        - `idp_connection_type: optional string or null`

      - `FederatedIdentityActor object`

        A federated external workload authenticated via a verified OIDC token.

        Carries the verified issuer, subject, and audience claims from the
        presented JWT.

        - `type: optional "federated_identity_actor"`

          default: federated_identity_actor

        - `issuer: string`

        - `subject: string`

        - `audience: optional array of string`

        - `ip_address: optional string or null`

        - `user_agent: optional string or null`

      - `FederatedActor object`

        An external identity asserted by a trusted provider — a cloud-provider
        gateway or a customer-registered federation issuer — acting without an
        Anthropic-provisioned account or service account.

        - `type: optional "federated_actor"`

          default: federated_actor

        - `provider: Aws or Azure or Gcp or Oidc`

          - `Aws object`

            Asserting party: the AWS account the organization is bound to.

            - `type: optional "aws"`

              default: aws

            - `account_id: string`

            - `signed_principal: string`

              The AWS-signed ARN of the IAM principal that requested the token.

          - `Azure object`

            Asserting party: the Azure subscription the organization is bound to.

            - `type: optional "azure"`

              default: azure

            - `subscription_id: string`

          - `Gcp object`

            Asserting party: the GCP project the organization is bound to.

            - `type: optional "gcp"`

              default: gcp

            - `project_number: string`

          - `Oidc object`

            Asserting party: a customer-registered OIDC federation issuer.

            - `type: optional "oidc"`

              default: oidc

            - `issuer: optional string or null`

              The federation issuer's URL. Null when the presented credential failed verification.

        - `ip_address: optional string or null`

        - `subject: optional string or null`

          The provider's verified identifier for the caller; its form depends on the provider.

        - `user_agent: optional string or null`

      - `AttestedDeviceActor object`

        An attested mobile device authenticated via Apple App Attest.

        - `type: optional "attested_device_actor"`

          default: attested_device_actor

        - `external_client_id: string`

        - `kid_hash: string`

        - `ip_address: optional string or null`

        - `user_agent: optional string or null`

    - `config_id: string`

      ID of the deleted repository configuration

    - `repo_name: string`

      Repository name at deletion time

    - `repo_owner: string`

      Repository owner at deletion time

    - `id: optional string`

      Unique identifier for the activity e.g. 'activity_abcd1234'

    - `created_at: optional string`

      When this activity occurred.

      format: date-time

    - `organization_id: optional string or null`

      Organization ID this activity is associated with

    - `organization_uuid: optional string or null`

      Organization UUID where the activity occurred. Null when the activity is not tied to an organization (for example, login and logout events or calls to the Compliance API).

  - `ClaudeCodeReviewRepositoryUpdated object`

    A Claude Code Review repository configuration was updated.

    - `type: optional "claude_code_review_repository_updated"`

      default: claude_code_review_repository_updated

    - `actor: APIActor or UserActor or UnauthenticatedUserActor or 9 more`

      - `APIActor object`

        - `type: optional "api_actor"`

          default: api_actor

        - `api_key_id: string`

        - `ip_address: string`

        - `user_agent: string`

      - `UserActor object`

        - `type: optional "user_actor"`

          default: user_actor

        - `email_address: string`

          format: email

        - `ip_address: string`

        - `user_agent: string`

        - `user_id: string`

      - `UnauthenticatedUserActor object`

        - `type: optional "unauthenticated_user_actor"`

          default: unauthenticated_user_actor

        - `ip_address: string`

        - `user_agent: string`

        - `unauthenticated_email_address: optional string or null`

          format: email

      - `AnthropicActor object`

        - `type: optional "anthropic_actor"`

          default: anthropic_actor

        - `email_address: optional string or null`

          format: email

      - `SystemActor object`

        Automated background processing performed by Anthropic systems, acting
        without a user or customer credential.

        - `type: optional "system_actor"`

          default: system_actor

        - `service: optional string or null`

          Name of the automated process that performed the action, when known.

      - `AgentActor object`

        An agent acting under its own identity rather than a user's.

        - `type: optional "agent_actor"`

          default: agent_actor

        - `agent_id: string`

          The agent's ID, such as "cagt_01HX...".

      - `AdminAPIKeyActor object`

        - `type: optional "admin_api_key_actor"`

          default: admin_api_key_actor

        - `admin_api_key_id: string`

        - `ip_address: string`

        - `user_agent: string`

      - `ServiceAccountActor object`

        - `type: optional "service_account_actor"`

          default: service_account_actor

        - `ip_address: string`

        - `service_account_id: string`

        - `user_agent: string`

      - `ScimDirectorySyncActor object`

        - `type: optional "scim_directory_sync_actor"`

          default: scim_directory_sync_actor

        - `directory_id: string`

        - `workos_event_id: string`

        - `idp_connection_type: optional string or null`

      - `FederatedIdentityActor object`

        A federated external workload authenticated via a verified OIDC token.

        Carries the verified issuer, subject, and audience claims from the
        presented JWT.

        - `type: optional "federated_identity_actor"`

          default: federated_identity_actor

        - `issuer: string`

        - `subject: string`

        - `audience: optional array of string`

        - `ip_address: optional string or null`

        - `user_agent: optional string or null`

      - `FederatedActor object`

        An external identity asserted by a trusted provider — a cloud-provider
        gateway or a customer-registered federation issuer — acting without an
        Anthropic-provisioned account or service account.

        - `type: optional "federated_actor"`

          default: federated_actor

        - `provider: Aws or Azure or Gcp or Oidc`

          - `Aws object`

            Asserting party: the AWS account the organization is bound to.

            - `type: optional "aws"`

              default: aws

            - `account_id: string`

            - `signed_principal: string`

              The AWS-signed ARN of the IAM principal that requested the token.

          - `Azure object`

            Asserting party: the Azure subscription the organization is bound to.

            - `type: optional "azure"`

              default: azure

            - `subscription_id: string`

          - `Gcp object`

            Asserting party: the GCP project the organization is bound to.

            - `type: optional "gcp"`

              default: gcp

            - `project_number: string`

          - `Oidc object`

            Asserting party: a customer-registered OIDC federation issuer.

            - `type: optional "oidc"`

              default: oidc

            - `issuer: optional string or null`

              The federation issuer's URL. Null when the presented credential failed verification.

        - `ip_address: optional string or null`

        - `subject: optional string or null`

          The provider's verified identifier for the caller; its form depends on the provider.

        - `user_agent: optional string or null`

      - `AttestedDeviceActor object`

        An attested mobile device authenticated via Apple App Attest.

        - `type: optional "attested_device_actor"`

          default: attested_device_actor

        - `external_client_id: string`

        - `kid_hash: string`

        - `ip_address: optional string or null`

        - `user_agent: optional string or null`

    - `config_id: string`

      ID of the repository configuration

    - `repo_name: string`

      Repository name

    - `repo_owner: string`

      Repository owner

    - `id: optional string`

      Unique identifier for the activity e.g. 'activity_abcd1234'

    - `approvals_enabled: optional boolean or null`

      Whether Claude Approvals is turned on after the change, for this repository or, when repo_name is "*", for all repositories of the GitHub organization. True doesn't override an off saved at another level: the repository, its GitHub organization or the whole Claude organization. Absent when no value is saved, which isn't an off (a repository then follows its GitHub organization's value), or when it was off before and after the change.

    - `created_at: optional string`

      When this activity occurred.

      format: date-time

    - `monthly_limit_usd_cents: optional number or null`

      This repository's monthly Code Review spend limit after the change, in US cents. Absent when the repository doesn't have its own limit. In that case, the organization's default (repo_monthly_limit_usd_cents on claude_code_review_config_updated) applies if one is set.

    - `organization_id: optional string or null`

      Organization ID this activity is associated with

    - `organization_uuid: optional string or null`

      Organization UUID where the activity occurred. Null when the activity is not tied to an organization (for example, login and logout events or calls to the Compliance API).

    - `previous_approvals_enabled: optional boolean or null`

      Whether Claude Approvals was turned on before the change. Absent when no value was saved (a repository then followed its GitHub organization's value), or when it was off before and after the change.

    - `previous_monthly_limit_usd_cents: optional number or null`

      Monthly Code Review spend limit, in US cents, set for this repository before the change. Absent when none was set.

    - `previous_review_level: optional string or null`

      Review level set for this repository's code reviews before the change: "low" (Quick), "medium" (Standard) or "high" (Deep). Absent when no level was set.

    - `review_level: optional string or null`

      Review level now set for this repository's code reviews: "low" (Quick), "medium" (Standard) or "high" (Deep). Absent when no level is set; the repository then uses the organization-wide level (review_level on claude_code_review_config_updated), or Standard if none is set.

    - `status: optional string or null`

      Status of the repository configuration after the change: "active" or "disabled". Absent when the change did not set a status.

    - `trigger_mode: optional string or null`

      Updated trigger mode

  - `ClaudeCodeRunnerDeleted object`

    A self-hosted runner was forcibly removed from its pool. Sessions assigned to the runner were returned to the pool queue, unless a session had already been requeued repeatedly, in which case it was marked stuck instead of being requeued again.

    - `type: optional "claude_code_runner_deleted"`

      default: claude_code_runner_deleted

    - `actor: APIActor or UserActor or UnauthenticatedUserActor or 9 more`

      - `APIActor object`

        - `type: optional "api_actor"`

          default: api_actor

        - `api_key_id: string`

        - `ip_address: string`

        - `user_agent: string`

      - `UserActor object`

        - `type: optional "user_actor"`

          default: user_actor

        - `email_address: string`

          format: email

        - `ip_address: string`

        - `user_agent: string`

        - `user_id: string`

      - `UnauthenticatedUserActor object`

        - `type: optional "unauthenticated_user_actor"`

          default: unauthenticated_user_actor

        - `ip_address: string`

        - `user_agent: string`

        - `unauthenticated_email_address: optional string or null`

          format: email

      - `AnthropicActor object`

        - `type: optional "anthropic_actor"`

          default: anthropic_actor

        - `email_address: optional string or null`

          format: email

      - `SystemActor object`

        Automated background processing performed by Anthropic systems, acting
        without a user or customer credential.

        - `type: optional "system_actor"`

          default: system_actor

        - `service: optional string or null`

          Name of the automated process that performed the action, when known.

      - `AgentActor object`

        An agent acting under its own identity rather than a user's.

        - `type: optional "agent_actor"`

          default: agent_actor

        - `agent_id: string`

          The agent's ID, such as "cagt_01HX...".

      - `AdminAPIKeyActor object`

        - `type: optional "admin_api_key_actor"`

          default: admin_api_key_actor

        - `admin_api_key_id: string`

        - `ip_address: string`

        - `user_agent: string`

      - `ServiceAccountActor object`

        - `type: optional "service_account_actor"`

          default: service_account_actor

        - `ip_address: string`

        - `service_account_id: string`

        - `user_agent: string`

      - `ScimDirectorySyncActor object`

        - `type: optional "scim_directory_sync_actor"`

          default: scim_directory_sync_actor

        - `directory_id: string`

        - `workos_event_id: string`

        - `idp_connection_type: optional string or null`

      - `FederatedIdentityActor object`

        A federated external workload authenticated via a verified OIDC token.

        Carries the verified issuer, subject, and audience claims from the
        presented JWT.

        - `type: optional "federated_identity_actor"`

          default: federated_identity_actor

        - `issuer: string`

        - `subject: string`

        - `audience: optional array of string`

        - `ip_address: optional string or null`

        - `user_agent: optional string or null`

      - `FederatedActor object`

        An external identity asserted by a trusted provider — a cloud-provider
        gateway or a customer-registered federation issuer — acting without an
        Anthropic-provisioned account or service account.

        - `type: optional "federated_actor"`

          default: federated_actor

        - `provider: Aws or Azure or Gcp or Oidc`

          - `Aws object`

            Asserting party: the AWS account the organization is bound to.

            - `type: optional "aws"`

              default: aws

            - `account_id: string`

            - `signed_principal: string`

              The AWS-signed ARN of the IAM principal that requested the token.

          - `Azure object`

            Asserting party: the Azure subscription the organization is bound to.

            - `type: optional "azure"`

              default: azure

            - `subscription_id: string`

          - `Gcp object`

            Asserting party: the GCP project the organization is bound to.

            - `type: optional "gcp"`

              default: gcp

            - `project_number: string`

          - `Oidc object`

            Asserting party: a customer-registered OIDC federation issuer.

            - `type: optional "oidc"`

              default: oidc

            - `issuer: optional string or null`

              The federation issuer's URL. Null when the presented credential failed verification.

        - `ip_address: optional string or null`

        - `subject: optional string or null`

          The provider's verified identifier for the caller; its form depends on the provider.

        - `user_agent: optional string or null`

      - `AttestedDeviceActor object`

        An attested mobile device authenticated via Apple App Attest.

        - `type: optional "attested_device_actor"`

          default: attested_device_actor

        - `external_client_id: string`

        - `kid_hash: string`

        - `ip_address: optional string or null`

        - `user_agent: optional string or null`

    - `runner_id: string`

      The runner that was removed, e.g. "ccrunner_01HX...".

    - `id: optional string`

      Unique identifier for the activity e.g. 'activity_abcd1234'

    - `created_at: optional string`

      When this activity occurred.

      format: date-time

    - `organization_id: optional string or null`

      Organization ID this activity is associated with

    - `organization_uuid: optional string or null`

      Organization UUID where the activity occurred. Null when the activity is not tied to an organization (for example, login and logout events or calls to the Compliance API).

    - `runner_pool_id: optional string or null`

      The pool the runner was removed from, e.g. "ccpool_01HX...".

  - `ClaudeCodeRunnerPoolCreated object`

    A self-hosted runner pool for Claude Code was created.

    - `type: optional "claude_code_runner_pool_created"`

      default: claude_code_runner_pool_created

    - `actor: APIActor or UserActor or UnauthenticatedUserActor or 9 more`

      - `APIActor object`

        - `type: optional "api_actor"`

          default: api_actor

        - `api_key_id: string`

        - `ip_address: string`

        - `user_agent: string`

      - `UserActor object`

        - `type: optional "user_actor"`

          default: user_actor

        - `email_address: string`

          format: email

        - `ip_address: string`

        - `user_agent: string`

        - `user_id: string`

      - `UnauthenticatedUserActor object`

        - `type: optional "unauthenticated_user_actor"`

          default: unauthenticated_user_actor

        - `ip_address: string`

        - `user_agent: string`

        - `unauthenticated_email_address: optional string or null`

          format: email

      - `AnthropicActor object`

        - `type: optional "anthropic_actor"`

          default: anthropic_actor

        - `email_address: optional string or null`

          format: email

      - `SystemActor object`

        Automated background processing performed by Anthropic systems, acting
        without a user or customer credential.

        - `type: optional "system_actor"`

          default: system_actor

        - `service: optional string or null`

          Name of the automated process that performed the action, when known.

      - `AgentActor object`

        An agent acting under its own identity rather than a user's.

        - `type: optional "agent_actor"`

          default: agent_actor

        - `agent_id: string`

          The agent's ID, such as "cagt_01HX...".

      - `AdminAPIKeyActor object`

        - `type: optional "admin_api_key_actor"`

          default: admin_api_key_actor

        - `admin_api_key_id: string`

        - `ip_address: string`

        - `user_agent: string`

      - `ServiceAccountActor object`

        - `type: optional "service_account_actor"`

          default: service_account_actor

        - `ip_address: string`

        - `service_account_id: string`

        - `user_agent: string`

      - `ScimDirectorySyncActor object`

        - `type: optional "scim_directory_sync_actor"`

          default: scim_directory_sync_actor

        - `directory_id: string`

        - `workos_event_id: string`

        - `idp_connection_type: optional string or null`

      - `FederatedIdentityActor object`

        A federated external workload authenticated via a verified OIDC token.

        Carries the verified issuer, subject, and audience claims from the
        presented JWT.

        - `type: optional "federated_identity_actor"`

          default: federated_identity_actor

        - `issuer: string`

        - `subject: string`

        - `audience: optional array of string`

        - `ip_address: optional string or null`

        - `user_agent: optional string or null`

      - `FederatedActor object`

        An external identity asserted by a trusted provider — a cloud-provider
        gateway or a customer-registered federation issuer — acting without an
        Anthropic-provisioned account or service account.

        - `type: optional "federated_actor"`

          default: federated_actor

        - `provider: Aws or Azure or Gcp or Oidc`

          - `Aws object`

            Asserting party: the AWS account the organization is bound to.

            - `type: optional "aws"`

              default: aws

            - `account_id: string`

            - `signed_principal: string`

              The AWS-signed ARN of the IAM principal that requested the token.

          - `Azure object`

            Asserting party: the Azure subscription the organization is bound to.

            - `type: optional "azure"`

              default: azure

            - `subscription_id: string`

          - `Gcp object`

            Asserting party: the GCP project the organization is bound to.

            - `type: optional "gcp"`

              default: gcp

            - `project_number: string`

          - `Oidc object`

            Asserting party: a customer-registered OIDC federation issuer.

            - `type: optional "oidc"`

              default: oidc

            - `issuer: optional string or null`

              The federation issuer's URL. Null when the presented credential failed verification.

        - `ip_address: optional string or null`

        - `subject: optional string or null`

          The provider's verified identifier for the caller; its form depends on the provider.

        - `user_agent: optional string or null`

      - `AttestedDeviceActor object`

        An attested mobile device authenticated via Apple App Attest.

        - `type: optional "attested_device_actor"`

          default: attested_device_actor

        - `external_client_id: string`

        - `kid_hash: string`

        - `ip_address: optional string or null`

        - `user_agent: optional string or null`

    - `display_name: string`

      The display name the pool was created with.

    - `runner_pool_id: string`

      The runner pool that was created, e.g. "ccpool_01HX...".

    - `id: optional string`

      Unique identifier for the activity e.g. 'activity_abcd1234'

    - `created_at: optional string`

      When this activity occurred.

      format: date-time

    - `organization_id: optional string or null`

      Organization ID this activity is associated with

    - `organization_uuid: optional string or null`

      Organization UUID where the activity occurred. Null when the activity is not tied to an organization (for example, login and logout events or calls to the Compliance API).

  - `ClaudeCodeRunnerPoolDeleted object`

    A self-hosted runner pool was deleted.

    - `type: optional "claude_code_runner_pool_deleted"`

      default: claude_code_runner_pool_deleted

    - `actor: APIActor or UserActor or UnauthenticatedUserActor or 9 more`

      - `APIActor object`

        - `type: optional "api_actor"`

          default: api_actor

        - `api_key_id: string`

        - `ip_address: string`

        - `user_agent: string`

      - `UserActor object`

        - `type: optional "user_actor"`

          default: user_actor

        - `email_address: string`

          format: email

        - `ip_address: string`

        - `user_agent: string`

        - `user_id: string`

      - `UnauthenticatedUserActor object`

        - `type: optional "unauthenticated_user_actor"`

          default: unauthenticated_user_actor

        - `ip_address: string`

        - `user_agent: string`

        - `unauthenticated_email_address: optional string or null`

          format: email

      - `AnthropicActor object`

        - `type: optional "anthropic_actor"`

          default: anthropic_actor

        - `email_address: optional string or null`

          format: email

      - `SystemActor object`

        Automated background processing performed by Anthropic systems, acting
        without a user or customer credential.

        - `type: optional "system_actor"`

          default: system_actor

        - `service: optional string or null`

          Name of the automated process that performed the action, when known.

      - `AgentActor object`

        An agent acting under its own identity rather than a user's.

        - `type: optional "agent_actor"`

          default: agent_actor

        - `agent_id: string`

          The agent's ID, such as "cagt_01HX...".

      - `AdminAPIKeyActor object`

        - `type: optional "admin_api_key_actor"`

          default: admin_api_key_actor

        - `admin_api_key_id: string`

        - `ip_address: string`

        - `user_agent: string`

      - `ServiceAccountActor object`

        - `type: optional "service_account_actor"`

          default: service_account_actor

        - `ip_address: string`

        - `service_account_id: string`

        - `user_agent: string`

      - `ScimDirectorySyncActor object`

        - `type: optional "scim_directory_sync_actor"`

          default: scim_directory_sync_actor

        - `directory_id: string`

        - `workos_event_id: string`

        - `idp_connection_type: optional string or null`

      - `FederatedIdentityActor object`

        A federated external workload authenticated via a verified OIDC token.

        Carries the verified issuer, subject, and audience claims from the
        presented JWT.

        - `type: optional "federated_identity_actor"`

          default: federated_identity_actor

        - `issuer: string`

        - `subject: string`

        - `audience: optional array of string`

        - `ip_address: optional string or null`

        - `user_agent: optional string or null`

      - `FederatedActor object`

        An external identity asserted by a trusted provider — a cloud-provider
        gateway or a customer-registered federation issuer — acting without an
        Anthropic-provisioned account or service account.

        - `type: optional "federated_actor"`

          default: federated_actor

        - `provider: Aws or Azure or Gcp or Oidc`

          - `Aws object`

            Asserting party: the AWS account the organization is bound to.

            - `type: optional "aws"`

              default: aws

            - `account_id: string`

            - `signed_principal: string`

              The AWS-signed ARN of the IAM principal that requested the token.

          - `Azure object`

            Asserting party: the Azure subscription the organization is bound to.

            - `type: optional "azure"`

              default: azure

            - `subscription_id: string`

          - `Gcp object`

            Asserting party: the GCP project the organization is bound to.

            - `type: optional "gcp"`

              default: gcp

            - `project_number: string`

          - `Oidc object`

            Asserting party: a customer-registered OIDC federation issuer.

            - `type: optional "oidc"`

              default: oidc

            - `issuer: optional string or null`

              The federation issuer's URL. Null when the presented credential failed verification.

        - `ip_address: optional string or null`

        - `subject: optional string or null`

          The provider's verified identifier for the caller; its form depends on the provider.

        - `user_agent: optional string or null`

      - `AttestedDeviceActor object`

        An attested mobile device authenticated via Apple App Attest.

        - `type: optional "attested_device_actor"`

          default: attested_device_actor

        - `external_client_id: string`

        - `kid_hash: string`

        - `ip_address: optional string or null`

        - `user_agent: optional string or null`

    - `runner_pool_id: string`

      The runner pool that was deleted, e.g. "ccpool_01HX...".

    - `id: optional string`

      Unique identifier for the activity e.g. 'activity_abcd1234'

    - `created_at: optional string`

      When this activity occurred.

      format: date-time

    - `display_name: optional string or null`

      The pool's display name at deletion time.

    - `organization_id: optional string or null`

      Organization ID this activity is associated with

    - `organization_uuid: optional string or null`

      Organization UUID where the activity occurred. Null when the activity is not tied to an organization (for example, login and logout events or calls to the Compliance API).

  - `ClaudeCodeRunnerPoolProxyKeyMinted object`

    An administrator minted an agent proxy key for a self-hosted runner pool: a key a customer-run agent proxy trades for short-lived proxy tokens. It cannot register runners. The key itself is never recorded.

    - `type: optional "claude_code_runner_pool_proxy_key_minted"`

      default: claude_code_runner_pool_proxy_key_minted

    - `actor: APIActor or UserActor or UnauthenticatedUserActor or 9 more`

      - `APIActor object`

        - `type: optional "api_actor"`

          default: api_actor

        - `api_key_id: string`

        - `ip_address: string`

        - `user_agent: string`

      - `UserActor object`

        - `type: optional "user_actor"`

          default: user_actor

        - `email_address: string`

          format: email

        - `ip_address: string`

        - `user_agent: string`

        - `user_id: string`

      - `UnauthenticatedUserActor object`

        - `type: optional "unauthenticated_user_actor"`

          default: unauthenticated_user_actor

        - `ip_address: string`

        - `user_agent: string`

        - `unauthenticated_email_address: optional string or null`

          format: email

      - `AnthropicActor object`

        - `type: optional "anthropic_actor"`

          default: anthropic_actor

        - `email_address: optional string or null`

          format: email

      - `SystemActor object`

        Automated background processing performed by Anthropic systems, acting
        without a user or customer credential.

        - `type: optional "system_actor"`

          default: system_actor

        - `service: optional string or null`

          Name of the automated process that performed the action, when known.

      - `AgentActor object`

        An agent acting under its own identity rather than a user's.

        - `type: optional "agent_actor"`

          default: agent_actor

        - `agent_id: string`

          The agent's ID, such as "cagt_01HX...".

      - `AdminAPIKeyActor object`

        - `type: optional "admin_api_key_actor"`

          default: admin_api_key_actor

        - `admin_api_key_id: string`

        - `ip_address: string`

        - `user_agent: string`

      - `ServiceAccountActor object`

        - `type: optional "service_account_actor"`

          default: service_account_actor

        - `ip_address: string`

        - `service_account_id: string`

        - `user_agent: string`

      - `ScimDirectorySyncActor object`

        - `type: optional "scim_directory_sync_actor"`

          default: scim_directory_sync_actor

        - `directory_id: string`

        - `workos_event_id: string`

        - `idp_connection_type: optional string or null`

      - `FederatedIdentityActor object`

        A federated external workload authenticated via a verified OIDC token.

        Carries the verified issuer, subject, and audience claims from the
        presented JWT.

        - `type: optional "federated_identity_actor"`

          default: federated_identity_actor

        - `issuer: string`

        - `subject: string`

        - `audience: optional array of string`

        - `ip_address: optional string or null`

        - `user_agent: optional string or null`

      - `FederatedActor object`

        An external identity asserted by a trusted provider — a cloud-provider
        gateway or a customer-registered federation issuer — acting without an
        Anthropic-provisioned account or service account.

        - `type: optional "federated_actor"`

          default: federated_actor

        - `provider: Aws or Azure or Gcp or Oidc`

          - `Aws object`

            Asserting party: the AWS account the organization is bound to.

            - `type: optional "aws"`

              default: aws

            - `account_id: string`

            - `signed_principal: string`

              The AWS-signed ARN of the IAM principal that requested the token.

          - `Azure object`

            Asserting party: the Azure subscription the organization is bound to.

            - `type: optional "azure"`

              default: azure

            - `subscription_id: string`

          - `Gcp object`

            Asserting party: the GCP project the organization is bound to.

            - `type: optional "gcp"`

              default: gcp

            - `project_number: string`

          - `Oidc object`

            Asserting party: a customer-registered OIDC federation issuer.

            - `type: optional "oidc"`

              default: oidc

            - `issuer: optional string or null`

              The federation issuer's URL. Null when the presented credential failed verification.

        - `ip_address: optional string or null`

        - `subject: optional string or null`

          The provider's verified identifier for the caller; its form depends on the provider.

        - `user_agent: optional string or null`

      - `AttestedDeviceActor object`

        An attested mobile device authenticated via Apple App Attest.

        - `type: optional "attested_device_actor"`

          default: attested_device_actor

        - `external_client_id: string`

        - `kid_hash: string`

        - `ip_address: optional string or null`

        - `user_agent: optional string or null`

    - `jti: string`

      The minted key's unique identifier (its JWT `jti` claim), usable to revoke that key later.

    - `runner_pool_id: string`

      The runner pool the key was minted for, e.g. "ccpool_01HX...".

    - `id: optional string`

      Unique identifier for the activity e.g. 'activity_abcd1234'

    - `created_at: optional string`

      When this activity occurred.

      format: date-time

    - `expires_at: optional string or null`

      When the minted key expires.

      format: date-time

    - `organization_id: optional string or null`

      Organization ID this activity is associated with

    - `organization_uuid: optional string or null`

      Organization UUID where the activity occurred. Null when the activity is not tied to an organization (for example, login and logout events or calls to the Compliance API).

  - `ClaudeCodeRunnerPoolSecretMinted object`

    A registration key for a self-hosted runner pool was minted. Runners present this key to join the pool. The key itself is never recorded.

    - `type: optional "claude_code_runner_pool_secret_minted"`

      default: claude_code_runner_pool_secret_minted

    - `actor: APIActor or UserActor or UnauthenticatedUserActor or 9 more`

      - `APIActor object`

        - `type: optional "api_actor"`

          default: api_actor

        - `api_key_id: string`

        - `ip_address: string`

        - `user_agent: string`

      - `UserActor object`

        - `type: optional "user_actor"`

          default: user_actor

        - `email_address: string`

          format: email

        - `ip_address: string`

        - `user_agent: string`

        - `user_id: string`

      - `UnauthenticatedUserActor object`

        - `type: optional "unauthenticated_user_actor"`

          default: unauthenticated_user_actor

        - `ip_address: string`

        - `user_agent: string`

        - `unauthenticated_email_address: optional string or null`

          format: email

      - `AnthropicActor object`

        - `type: optional "anthropic_actor"`

          default: anthropic_actor

        - `email_address: optional string or null`

          format: email

      - `SystemActor object`

        Automated background processing performed by Anthropic systems, acting
        without a user or customer credential.

        - `type: optional "system_actor"`

          default: system_actor

        - `service: optional string or null`

          Name of the automated process that performed the action, when known.

      - `AgentActor object`

        An agent acting under its own identity rather than a user's.

        - `type: optional "agent_actor"`

          default: agent_actor

        - `agent_id: string`

          The agent's ID, such as "cagt_01HX...".

      - `AdminAPIKeyActor object`

        - `type: optional "admin_api_key_actor"`

          default: admin_api_key_actor

        - `admin_api_key_id: string`

        - `ip_address: string`

        - `user_agent: string`

      - `ServiceAccountActor object`

        - `type: optional "service_account_actor"`

          default: service_account_actor

        - `ip_address: string`

        - `service_account_id: string`

        - `user_agent: string`

      - `ScimDirectorySyncActor object`

        - `type: optional "scim_directory_sync_actor"`

          default: scim_directory_sync_actor

        - `directory_id: string`

        - `workos_event_id: string`

        - `idp_connection_type: optional string or null`

      - `FederatedIdentityActor object`

        A federated external workload authenticated via a verified OIDC token.

        Carries the verified issuer, subject, and audience claims from the
        presented JWT.

        - `type: optional "federated_identity_actor"`

          default: federated_identity_actor

        - `issuer: string`

        - `subject: string`

        - `audience: optional array of string`

        - `ip_address: optional string or null`

        - `user_agent: optional string or null`

      - `FederatedActor object`

        An external identity asserted by a trusted provider — a cloud-provider
        gateway or a customer-registered federation issuer — acting without an
        Anthropic-provisioned account or service account.

        - `type: optional "federated_actor"`

          default: federated_actor

        - `provider: Aws or Azure or Gcp or Oidc`

          - `Aws object`

            Asserting party: the AWS account the organization is bound to.

            - `type: optional "aws"`

              default: aws

            - `account_id: string`

            - `signed_principal: string`

              The AWS-signed ARN of the IAM principal that requested the token.

          - `Azure object`

            Asserting party: the Azure subscription the organization is bound to.

            - `type: optional "azure"`

              default: azure

            - `subscription_id: string`

          - `Gcp object`

            Asserting party: the GCP project the organization is bound to.

            - `type: optional "gcp"`

              default: gcp

            - `project_number: string`

          - `Oidc object`

            Asserting party: a customer-registered OIDC federation issuer.

            - `type: optional "oidc"`

              default: oidc

            - `issuer: optional string or null`

              The federation issuer's URL. Null when the presented credential failed verification.

        - `ip_address: optional string or null`

        - `subject: optional string or null`

          The provider's verified identifier for the caller; its form depends on the provider.

        - `user_agent: optional string or null`

      - `AttestedDeviceActor object`

        An attested mobile device authenticated via Apple App Attest.

        - `type: optional "attested_device_actor"`

          default: attested_device_actor

        - `external_client_id: string`

        - `kid_hash: string`

        - `ip_address: optional string or null`

        - `user_agent: optional string or null`

    - `jti: string`

      The minted key's unique identifier (its JWT `jti` claim), usable to revoke that key later.

    - `runner_pool_id: string`

      The runner pool the key was minted for, e.g. "ccpool_01HX...".

    - `id: optional string`

      Unique identifier for the activity e.g. 'activity_abcd1234'

    - `created_at: optional string`

      When this activity occurred.

      format: date-time

    - `expires_at: optional string or null`

      When the minted key expires.

      format: date-time

    - `label: optional string or null`

      The label the key was minted with. The key minted automatically when a pool is created carries the label "Initial key".

    - `organization_id: optional string or null`

      Organization ID this activity is associated with

    - `organization_uuid: optional string or null`

      Organization UUID where the activity occurred. Null when the activity is not tied to an organization (for example, login and logout events or calls to the Compliance API).

  - `ClaudeCodeRunnerPoolSessionQueueUpdated object`

    An admin changed a session's position in its self-hosted runner pool's queue: requeued it onto a different runner, dismissed it from the queue, or re-admitted it for another runner provisioning attempt.

    - `type: optional "claude_code_runner_pool_session_queue_updated"`

      default: claude_code_runner_pool_session_queue_updated

    - `action: "dismissed" or "provisioning_retried" or "requeued" or "unspecified"`

      What changed about the session's queue state.

      - `"dismissed"`

      - `"provisioning_retried"`

      - `"requeued"`

      - `"unspecified"`

    - `actor: APIActor or UserActor or UnauthenticatedUserActor or 9 more`

      - `APIActor object`

        - `type: optional "api_actor"`

          default: api_actor

        - `api_key_id: string`

        - `ip_address: string`

        - `user_agent: string`

      - `UserActor object`

        - `type: optional "user_actor"`

          default: user_actor

        - `email_address: string`

          format: email

        - `ip_address: string`

        - `user_agent: string`

        - `user_id: string`

      - `UnauthenticatedUserActor object`

        - `type: optional "unauthenticated_user_actor"`

          default: unauthenticated_user_actor

        - `ip_address: string`

        - `user_agent: string`

        - `unauthenticated_email_address: optional string or null`

          format: email

      - `AnthropicActor object`

        - `type: optional "anthropic_actor"`

          default: anthropic_actor

        - `email_address: optional string or null`

          format: email

      - `SystemActor object`

        Automated background processing performed by Anthropic systems, acting
        without a user or customer credential.

        - `type: optional "system_actor"`

          default: system_actor

        - `service: optional string or null`

          Name of the automated process that performed the action, when known.

      - `AgentActor object`

        An agent acting under its own identity rather than a user's.

        - `type: optional "agent_actor"`

          default: agent_actor

        - `agent_id: string`

          The agent's ID, such as "cagt_01HX...".

      - `AdminAPIKeyActor object`

        - `type: optional "admin_api_key_actor"`

          default: admin_api_key_actor

        - `admin_api_key_id: string`

        - `ip_address: string`

        - `user_agent: string`

      - `ServiceAccountActor object`

        - `type: optional "service_account_actor"`

          default: service_account_actor

        - `ip_address: string`

        - `service_account_id: string`

        - `user_agent: string`

      - `ScimDirectorySyncActor object`

        - `type: optional "scim_directory_sync_actor"`

          default: scim_directory_sync_actor

        - `directory_id: string`

        - `workos_event_id: string`

        - `idp_connection_type: optional string or null`

      - `FederatedIdentityActor object`

        A federated external workload authenticated via a verified OIDC token.

        Carries the verified issuer, subject, and audience claims from the
        presented JWT.

        - `type: optional "federated_identity_actor"`

          default: federated_identity_actor

        - `issuer: string`

        - `subject: string`

        - `audience: optional array of string`

        - `ip_address: optional string or null`

        - `user_agent: optional string or null`

      - `FederatedActor object`

        An external identity asserted by a trusted provider — a cloud-provider
        gateway or a customer-registered federation issuer — acting without an
        Anthropic-provisioned account or service account.

        - `type: optional "federated_actor"`

          default: federated_actor

        - `provider: Aws or Azure or Gcp or Oidc`

          - `Aws object`

            Asserting party: the AWS account the organization is bound to.

            - `type: optional "aws"`

              default: aws

            - `account_id: string`

            - `signed_principal: string`

              The AWS-signed ARN of the IAM principal that requested the token.

          - `Azure object`

            Asserting party: the Azure subscription the organization is bound to.

            - `type: optional "azure"`

              default: azure

            - `subscription_id: string`

          - `Gcp object`

            Asserting party: the GCP project the organization is bound to.

            - `type: optional "gcp"`

              default: gcp

            - `project_number: string`

          - `Oidc object`

            Asserting party: a customer-registered OIDC federation issuer.

            - `type: optional "oidc"`

              default: oidc

            - `issuer: optional string or null`

              The federation issuer's URL. Null when the presented credential failed verification.

        - `ip_address: optional string or null`

        - `subject: optional string or null`

          The provider's verified identifier for the caller; its form depends on the provider.

        - `user_agent: optional string or null`

      - `AttestedDeviceActor object`

        An attested mobile device authenticated via Apple App Attest.

        - `type: optional "attested_device_actor"`

          default: attested_device_actor

        - `external_client_id: string`

        - `kid_hash: string`

        - `ip_address: optional string or null`

        - `user_agent: optional string or null`

    - `session_id: string`

      The session whose queue state changed, e.g. "cse_01HX...".

    - `id: optional string`

      Unique identifier for the activity e.g. 'activity_abcd1234'

    - `created_at: optional string`

      When this activity occurred.

      format: date-time

    - `excluded_runner_id: optional string or null`

      The runner the session was moved off, when action is "requeued", e.g. "ccrunner_01HX...".

    - `organization_id: optional string or null`

      Organization ID this activity is associated with

    - `organization_uuid: optional string or null`

      Organization UUID where the activity occurred. Null when the activity is not tied to an organization (for example, login and logout events or calls to the Compliance API).

    - `runner_pool_id: optional string or null`

      The runner pool whose queue the session is in, when known, e.g. "ccpool_01HX...".

  - `ClaudeCodeRunnerPoolUpdated object`

    A self-hosted runner pool's settings were updated.

    - `type: optional "claude_code_runner_pool_updated"`

      default: claude_code_runner_pool_updated

    - `actor: APIActor or UserActor or UnauthenticatedUserActor or 9 more`

      - `APIActor object`

        - `type: optional "api_actor"`

          default: api_actor

        - `api_key_id: string`

        - `ip_address: string`

        - `user_agent: string`

      - `UserActor object`

        - `type: optional "user_actor"`

          default: user_actor

        - `email_address: string`

          format: email

        - `ip_address: string`

        - `user_agent: string`

        - `user_id: string`

      - `UnauthenticatedUserActor object`

        - `type: optional "unauthenticated_user_actor"`

          default: unauthenticated_user_actor

        - `ip_address: string`

        - `user_agent: string`

        - `unauthenticated_email_address: optional string or null`

          format: email

      - `AnthropicActor object`

        - `type: optional "anthropic_actor"`

          default: anthropic_actor

        - `email_address: optional string or null`

          format: email

      - `SystemActor object`

        Automated background processing performed by Anthropic systems, acting
        without a user or customer credential.

        - `type: optional "system_actor"`

          default: system_actor

        - `service: optional string or null`

          Name of the automated process that performed the action, when known.

      - `AgentActor object`

        An agent acting under its own identity rather than a user's.

        - `type: optional "agent_actor"`

          default: agent_actor

        - `agent_id: string`

          The agent's ID, such as "cagt_01HX...".

      - `AdminAPIKeyActor object`

        - `type: optional "admin_api_key_actor"`

          default: admin_api_key_actor

        - `admin_api_key_id: string`

        - `ip_address: string`

        - `user_agent: string`

      - `ServiceAccountActor object`

        - `type: optional "service_account_actor"`

          default: service_account_actor

        - `ip_address: string`

        - `service_account_id: string`

        - `user_agent: string`

      - `ScimDirectorySyncActor object`

        - `type: optional "scim_directory_sync_actor"`

          default: scim_directory_sync_actor

        - `directory_id: string`

        - `workos_event_id: string`

        - `idp_connection_type: optional string or null`

      - `FederatedIdentityActor object`

        A federated external workload authenticated via a verified OIDC token.

        Carries the verified issuer, subject, and audience claims from the
        presented JWT.

        - `type: optional "federated_identity_actor"`

          default: federated_identity_actor

        - `issuer: string`

        - `subject: string`

        - `audience: optional array of string`

        - `ip_address: optional string or null`

        - `user_agent: optional string or null`

      - `FederatedActor object`

        An external identity asserted by a trusted provider — a cloud-provider
        gateway or a customer-registered federation issuer — acting without an
        Anthropic-provisioned account or service account.

        - `type: optional "federated_actor"`

          default: federated_actor

        - `provider: Aws or Azure or Gcp or Oidc`

          - `Aws object`

            Asserting party: the AWS account the organization is bound to.

            - `type: optional "aws"`

              default: aws

            - `account_id: string`

            - `signed_principal: string`

              The AWS-signed ARN of the IAM principal that requested the token.

          - `Azure object`

            Asserting party: the Azure subscription the organization is bound to.

            - `type: optional "azure"`

              default: azure

            - `subscription_id: string`

          - `Gcp object`

            Asserting party: the GCP project the organization is bound to.

            - `type: optional "gcp"`

              default: gcp

            - `project_number: string`

          - `Oidc object`

            Asserting party: a customer-registered OIDC federation issuer.

            - `type: optional "oidc"`

              default: oidc

            - `issuer: optional string or null`

              The federation issuer's URL. Null when the presented credential failed verification.

        - `ip_address: optional string or null`

        - `subject: optional string or null`

          The provider's verified identifier for the caller; its form depends on the provider.

        - `user_agent: optional string or null`

      - `AttestedDeviceActor object`

        An attested mobile device authenticated via Apple App Attest.

        - `type: optional "attested_device_actor"`

          default: attested_device_actor

        - `external_client_id: string`

        - `kid_hash: string`

        - `ip_address: optional string or null`

        - `user_agent: optional string or null`

    - `display_name: string`

      The pool's display name after the update.

    - `runner_pool_id: string`

      The runner pool that was updated, e.g. "ccpool_01HX...".

    - `id: optional string`

      Unique identifier for the activity e.g. 'activity_abcd1234'

    - `created_at: optional string`

      When this activity occurred.

      format: date-time

    - `organization_id: optional string or null`

      Organization ID this activity is associated with

    - `organization_uuid: optional string or null`

      Organization UUID where the activity occurred. Null when the activity is not tied to an organization (for example, login and logout events or calls to the Compliance API).

    - `previous_display_name: optional string or null`

      The pool's display name before the update. Absent when the name was unchanged or the previous value was unavailable.

  - `ClaudeCodeSecurityCenterConfigUpdated object`

    Claude Code Security Center scanning was enabled/disabled for an org.

    - `type: optional "claude_code_security_center_config_updated"`

      default: claude_code_security_center_config_updated

    - `actor: APIActor or UserActor or UnauthenticatedUserActor or 9 more`

      - `APIActor object`

        - `type: optional "api_actor"`

          default: api_actor

        - `api_key_id: string`

        - `ip_address: string`

        - `user_agent: string`

      - `UserActor object`

        - `type: optional "user_actor"`

          default: user_actor

        - `email_address: string`

          format: email

        - `ip_address: string`

        - `user_agent: string`

        - `user_id: string`

      - `UnauthenticatedUserActor object`

        - `type: optional "unauthenticated_user_actor"`

          default: unauthenticated_user_actor

        - `ip_address: string`

        - `user_agent: string`

        - `unauthenticated_email_address: optional string or null`

          format: email

      - `AnthropicActor object`

        - `type: optional "anthropic_actor"`

          default: anthropic_actor

        - `email_address: optional string or null`

          format: email

      - `SystemActor object`

        Automated background processing performed by Anthropic systems, acting
        without a user or customer credential.

        - `type: optional "system_actor"`

          default: system_actor

        - `service: optional string or null`

          Name of the automated process that performed the action, when known.

      - `AgentActor object`

        An agent acting under its own identity rather than a user's.

        - `type: optional "agent_actor"`

          default: agent_actor

        - `agent_id: string`

          The agent's ID, such as "cagt_01HX...".

      - `AdminAPIKeyActor object`

        - `type: optional "admin_api_key_actor"`

          default: admin_api_key_actor

        - `admin_api_key_id: string`

        - `ip_address: string`

        - `user_agent: string`

      - `ServiceAccountActor object`

        - `type: optional "service_account_actor"`

          default: service_account_actor

        - `ip_address: string`

        - `service_account_id: string`

        - `user_agent: string`

      - `ScimDirectorySyncActor object`

        - `type: optional "scim_directory_sync_actor"`

          default: scim_directory_sync_actor

        - `directory_id: string`

        - `workos_event_id: string`

        - `idp_connection_type: optional string or null`

      - `FederatedIdentityActor object`

        A federated external workload authenticated via a verified OIDC token.

        Carries the verified issuer, subject, and audience claims from the
        presented JWT.

        - `type: optional "federated_identity_actor"`

          default: federated_identity_actor

        - `issuer: string`

        - `subject: string`

        - `audience: optional array of string`

        - `ip_address: optional string or null`

        - `user_agent: optional string or null`

      - `FederatedActor object`

        An external identity asserted by a trusted provider — a cloud-provider
        gateway or a customer-registered federation issuer — acting without an
        Anthropic-provisioned account or service account.

        - `type: optional "federated_actor"`

          default: federated_actor

        - `provider: Aws or Azure or Gcp or Oidc`

          - `Aws object`

            Asserting party: the AWS account the organization is bound to.

            - `type: optional "aws"`

              default: aws

            - `account_id: string`

            - `signed_principal: string`

              The AWS-signed ARN of the IAM principal that requested the token.

          - `Azure object`

            Asserting party: the Azure subscription the organization is bound to.

            - `type: optional "azure"`

              default: azure

            - `subscription_id: string`

          - `Gcp object`

            Asserting party: the GCP project the organization is bound to.

            - `type: optional "gcp"`

              default: gcp

            - `project_number: string`

          - `Oidc object`

            Asserting party: a customer-registered OIDC federation issuer.

            - `type: optional "oidc"`

              default: oidc

            - `issuer: optional string or null`

              The federation issuer's URL. Null when the presented credential failed verification.

        - `ip_address: optional string or null`

        - `subject: optional string or null`

          The provider's verified identifier for the caller; its form depends on the provider.

        - `user_agent: optional string or null`

      - `AttestedDeviceActor object`

        An attested mobile device authenticated via Apple App Attest.

        - `type: optional "attested_device_actor"`

          default: attested_device_actor

        - `external_client_id: string`

        - `kid_hash: string`

        - `ip_address: optional string or null`

        - `user_agent: optional string or null`

    - `enabled: boolean`

      Whether Security Center is now enabled

    - `id: optional string`

      Unique identifier for the activity e.g. 'activity_abcd1234'

    - `created_at: optional string`

      When this activity occurred.

      format: date-time

    - `environment_id: optional string or null`

      Environment used for security scanning

    - `organization_id: optional string or null`

      Organization ID this activity is associated with

    - `organization_uuid: optional string or null`

      Organization UUID where the activity occurred. Null when the activity is not tied to an organization (for example, login and logout events or calls to the Compliance API).

  - `ClaudeCodeSecurityScanCancelled object`

    In-flight Claude Code Security scans were cancelled for a project.

    - `type: optional "claude_code_security_scan_cancelled"`

      default: claude_code_security_scan_cancelled

    - `actor: APIActor or UserActor or UnauthenticatedUserActor or 9 more`

      - `APIActor object`

        - `type: optional "api_actor"`

          default: api_actor

        - `api_key_id: string`

        - `ip_address: string`

        - `user_agent: string`

      - `UserActor object`

        - `type: optional "user_actor"`

          default: user_actor

        - `email_address: string`

          format: email

        - `ip_address: string`

        - `user_agent: string`

        - `user_id: string`

      - `UnauthenticatedUserActor object`

        - `type: optional "unauthenticated_user_actor"`

          default: unauthenticated_user_actor

        - `ip_address: string`

        - `user_agent: string`

        - `unauthenticated_email_address: optional string or null`

          format: email

      - `AnthropicActor object`

        - `type: optional "anthropic_actor"`

          default: anthropic_actor

        - `email_address: optional string or null`

          format: email

      - `SystemActor object`

        Automated background processing performed by Anthropic systems, acting
        without a user or customer credential.

        - `type: optional "system_actor"`

          default: system_actor

        - `service: optional string or null`

          Name of the automated process that performed the action, when known.

      - `AgentActor object`

        An agent acting under its own identity rather than a user's.

        - `type: optional "agent_actor"`

          default: agent_actor

        - `agent_id: string`

          The agent's ID, such as "cagt_01HX...".

      - `AdminAPIKeyActor object`

        - `type: optional "admin_api_key_actor"`

          default: admin_api_key_actor

        - `admin_api_key_id: string`

        - `ip_address: string`

        - `user_agent: string`

      - `ServiceAccountActor object`

        - `type: optional "service_account_actor"`

          default: service_account_actor

        - `ip_address: string`

        - `service_account_id: string`

        - `user_agent: string`

      - `ScimDirectorySyncActor object`

        - `type: optional "scim_directory_sync_actor"`

          default: scim_directory_sync_actor

        - `directory_id: string`

        - `workos_event_id: string`

        - `idp_connection_type: optional string or null`

      - `FederatedIdentityActor object`

        A federated external workload authenticated via a verified OIDC token.

        Carries the verified issuer, subject, and audience claims from the
        presented JWT.

        - `type: optional "federated_identity_actor"`

          default: federated_identity_actor

        - `issuer: string`

        - `subject: string`

        - `audience: optional array of string`

        - `ip_address: optional string or null`

        - `user_agent: optional string or null`

      - `FederatedActor object`

        An external identity asserted by a trusted provider — a cloud-provider
        gateway or a customer-registered federation issuer — acting without an
        Anthropic-provisioned account or service account.

        - `type: optional "federated_actor"`

          default: federated_actor

        - `provider: Aws or Azure or Gcp or Oidc`

          - `Aws object`

            Asserting party: the AWS account the organization is bound to.

            - `type: optional "aws"`

              default: aws

            - `account_id: string`

            - `signed_principal: string`

              The AWS-signed ARN of the IAM principal that requested the token.

          - `Azure object`

            Asserting party: the Azure subscription the organization is bound to.

            - `type: optional "azure"`

              default: azure

            - `subscription_id: string`

          - `Gcp object`

            Asserting party: the GCP project the organization is bound to.

            - `type: optional "gcp"`

              default: gcp

            - `project_number: string`

          - `Oidc object`

            Asserting party: a customer-registered OIDC federation issuer.

            - `type: optional "oidc"`

              default: oidc

            - `issuer: optional string or null`

              The federation issuer's URL. Null when the presented credential failed verification.

        - `ip_address: optional string or null`

        - `subject: optional string or null`

          The provider's verified identifier for the caller; its form depends on the provider.

        - `user_agent: optional string or null`

      - `AttestedDeviceActor object`

        An attested mobile device authenticated via Apple App Attest.

        - `type: optional "attested_device_actor"`

          default: attested_device_actor

        - `external_client_id: string`

        - `kid_hash: string`

        - `ip_address: optional string or null`

        - `user_agent: optional string or null`

    - `scan_project_id: string`

      Tagged ID of the scan project

    - `scans_cancelled: number`

    - `id: optional string`

      Unique identifier for the activity e.g. 'activity_abcd1234'

    - `created_at: optional string`

      When this activity occurred.

      format: date-time

    - `organization_id: optional string or null`

      Organization ID this activity is associated with

    - `organization_uuid: optional string or null`

      Organization UUID where the activity occurred. Null when the activity is not tied to an organization (for example, login and logout events or calls to the Compliance API).

  - `ClaudeCodeSecurityScanCreated object`

    A Claude Code Security scan was started.

    - `type: optional "claude_code_security_scan_created"`

      default: claude_code_security_scan_created

    - `actor: APIActor or UserActor or UnauthenticatedUserActor or 9 more`

      - `APIActor object`

        - `type: optional "api_actor"`

          default: api_actor

        - `api_key_id: string`

        - `ip_address: string`

        - `user_agent: string`

      - `UserActor object`

        - `type: optional "user_actor"`

          default: user_actor

        - `email_address: string`

          format: email

        - `ip_address: string`

        - `user_agent: string`

        - `user_id: string`

      - `UnauthenticatedUserActor object`

        - `type: optional "unauthenticated_user_actor"`

          default: unauthenticated_user_actor

        - `ip_address: string`

        - `user_agent: string`

        - `unauthenticated_email_address: optional string or null`

          format: email

      - `AnthropicActor object`

        - `type: optional "anthropic_actor"`

          default: anthropic_actor

        - `email_address: optional string or null`

          format: email

      - `SystemActor object`

        Automated background processing performed by Anthropic systems, acting
        without a user or customer credential.

        - `type: optional "system_actor"`

          default: system_actor

        - `service: optional string or null`

          Name of the automated process that performed the action, when known.

      - `AgentActor object`

        An agent acting under its own identity rather than a user's.

        - `type: optional "agent_actor"`

          default: agent_actor

        - `agent_id: string`

          The agent's ID, such as "cagt_01HX...".

      - `AdminAPIKeyActor object`

        - `type: optional "admin_api_key_actor"`

          default: admin_api_key_actor

        - `admin_api_key_id: string`

        - `ip_address: string`

        - `user_agent: string`

      - `ServiceAccountActor object`

        - `type: optional "service_account_actor"`

          default: service_account_actor

        - `ip_address: string`

        - `service_account_id: string`

        - `user_agent: string`

      - `ScimDirectorySyncActor object`

        - `type: optional "scim_directory_sync_actor"`

          default: scim_directory_sync_actor

        - `directory_id: string`

        - `workos_event_id: string`

        - `idp_connection_type: optional string or null`

      - `FederatedIdentityActor object`

        A federated external workload authenticated via a verified OIDC token.

        Carries the verified issuer, subject, and audience claims from the
        presented JWT.

        - `type: optional "federated_identity_actor"`

          default: federated_identity_actor

        - `issuer: string`

        - `subject: string`

        - `audience: optional array of string`

        - `ip_address: optional string or null`

        - `user_agent: optional string or null`

      - `FederatedActor object`

        An external identity asserted by a trusted provider — a cloud-provider
        gateway or a customer-registered federation issuer — acting without an
        Anthropic-provisioned account or service account.

        - `type: optional "federated_actor"`

          default: federated_actor

        - `provider: Aws or Azure or Gcp or Oidc`

          - `Aws object`

            Asserting party: the AWS account the organization is bound to.

            - `type: optional "aws"`

              default: aws

            - `account_id: string`

            - `signed_principal: string`

              The AWS-signed ARN of the IAM principal that requested the token.

          - `Azure object`

            Asserting party: the Azure subscription the organization is bound to.

            - `type: optional "azure"`

              default: azure

            - `subscription_id: string`

          - `Gcp object`

            Asserting party: the GCP project the organization is bound to.

            - `type: optional "gcp"`

              default: gcp

            - `project_number: string`

          - `Oidc object`

            Asserting party: a customer-registered OIDC federation issuer.

            - `type: optional "oidc"`

              default: oidc

            - `issuer: optional string or null`

              The federation issuer's URL. Null when the presented credential failed verification.

        - `ip_address: optional string or null`

        - `subject: optional string or null`

          The provider's verified identifier for the caller; its form depends on the provider.

        - `user_agent: optional string or null`

      - `AttestedDeviceActor object`

        An attested mobile device authenticated via Apple App Attest.

        - `type: optional "attested_device_actor"`

          default: attested_device_actor

        - `external_client_id: string`

        - `kid_hash: string`

        - `ip_address: optional string or null`

        - `user_agent: optional string or null`

    - `scan_id: string`

      Tagged ID of the created scan

    - `scan_project_id: string`

      Tagged ID of the scan project the scan belongs to

    - `id: optional string`

      Unique identifier for the activity e.g. 'activity_abcd1234'

    - `created_at: optional string`

      When this activity occurred.

      format: date-time

    - `organization_id: optional string or null`

      Organization ID this activity is associated with

    - `organization_uuid: optional string or null`

      Organization UUID where the activity occurred. Null when the activity is not tied to an organization (for example, login and logout events or calls to the Compliance API).

  - `ClaudeCodeSecurityScanProjectMemberUpdated object`

    A person's access to a Claude Code Security scan project was granted, changed, or revoked.

    - `type: optional "claude_code_security_scan_project_member_updated"`

      default: claude_code_security_scan_project_member_updated

    - `action: "member_added" or "member_removed" or "member_role_changed" or "unspecified"`

      Whether the member was granted access, had their role changed, or was revoked. A member who becomes the scan project's owner, as recorded by a claude_security_scan_project_ownership_transferred entry, is also recorded as "member_removed"; they keep access as the owner.

      - `"member_added"`

      - `"member_removed"`

      - `"member_role_changed"`

      - `"unspecified"`

    - `actor: APIActor or UserActor or UnauthenticatedUserActor or 9 more`

      - `APIActor object`

        - `type: optional "api_actor"`

          default: api_actor

        - `api_key_id: string`

        - `ip_address: string`

        - `user_agent: string`

      - `UserActor object`

        - `type: optional "user_actor"`

          default: user_actor

        - `email_address: string`

          format: email

        - `ip_address: string`

        - `user_agent: string`

        - `user_id: string`

      - `UnauthenticatedUserActor object`

        - `type: optional "unauthenticated_user_actor"`

          default: unauthenticated_user_actor

        - `ip_address: string`

        - `user_agent: string`

        - `unauthenticated_email_address: optional string or null`

          format: email

      - `AnthropicActor object`

        - `type: optional "anthropic_actor"`

          default: anthropic_actor

        - `email_address: optional string or null`

          format: email

      - `SystemActor object`

        Automated background processing performed by Anthropic systems, acting
        without a user or customer credential.

        - `type: optional "system_actor"`

          default: system_actor

        - `service: optional string or null`

          Name of the automated process that performed the action, when known.

      - `AgentActor object`

        An agent acting under its own identity rather than a user's.

        - `type: optional "agent_actor"`

          default: agent_actor

        - `agent_id: string`

          The agent's ID, such as "cagt_01HX...".

      - `AdminAPIKeyActor object`

        - `type: optional "admin_api_key_actor"`

          default: admin_api_key_actor

        - `admin_api_key_id: string`

        - `ip_address: string`

        - `user_agent: string`

      - `ServiceAccountActor object`

        - `type: optional "service_account_actor"`

          default: service_account_actor

        - `ip_address: string`

        - `service_account_id: string`

        - `user_agent: string`

      - `ScimDirectorySyncActor object`

        - `type: optional "scim_directory_sync_actor"`

          default: scim_directory_sync_actor

        - `directory_id: string`

        - `workos_event_id: string`

        - `idp_connection_type: optional string or null`

      - `FederatedIdentityActor object`

        A federated external workload authenticated via a verified OIDC token.

        Carries the verified issuer, subject, and audience claims from the
        presented JWT.

        - `type: optional "federated_identity_actor"`

          default: federated_identity_actor

        - `issuer: string`

        - `subject: string`

        - `audience: optional array of string`

        - `ip_address: optional string or null`

        - `user_agent: optional string or null`

      - `FederatedActor object`

        An external identity asserted by a trusted provider — a cloud-provider
        gateway or a customer-registered federation issuer — acting without an
        Anthropic-provisioned account or service account.

        - `type: optional "federated_actor"`

          default: federated_actor

        - `provider: Aws or Azure or Gcp or Oidc`

          - `Aws object`

            Asserting party: the AWS account the organization is bound to.

            - `type: optional "aws"`

              default: aws

            - `account_id: string`

            - `signed_principal: string`

              The AWS-signed ARN of the IAM principal that requested the token.

          - `Azure object`

            Asserting party: the Azure subscription the organization is bound to.

            - `type: optional "azure"`

              default: azure

            - `subscription_id: string`

          - `Gcp object`

            Asserting party: the GCP project the organization is bound to.

            - `type: optional "gcp"`

              default: gcp

            - `project_number: string`

          - `Oidc object`

            Asserting party: a customer-registered OIDC federation issuer.

            - `type: optional "oidc"`

              default: oidc

            - `issuer: optional string or null`

              The federation issuer's URL. Null when the presented credential failed verification.

        - `ip_address: optional string or null`

        - `subject: optional string or null`

          The provider's verified identifier for the caller; its form depends on the provider.

        - `user_agent: optional string or null`

      - `AttestedDeviceActor object`

        An attested mobile device authenticated via Apple App Attest.

        - `type: optional "attested_device_actor"`

          default: attested_device_actor

        - `external_client_id: string`

        - `kid_hash: string`

        - `ip_address: optional string or null`

        - `user_agent: optional string or null`

    - `member_id: string`

      Tagged ID of the member whose access changed

    - `scan_project_id: string`

      Tagged ID of the scan project

    - `id: optional string`

      Unique identifier for the activity e.g. 'activity_abcd1234'

    - `access_via: optional "member" or "organization_admin" or "organization_capability" or 3 more or null`

      How the actor was authorized to make this change: "owner" (the scan project's owner), "member" (an individually added member), "organization_share" (the project is shared with the actor's organization), "organization_admin" (an administrator of the organization's security scanning), or "organization_capability" (one of the organization's all-projects capabilities, such as "Manage all projects", which apply to every project in their workspace). Absent when no project relationship was involved (for example, an automated change); events recorded before this field was introduced omit it.

      - `"member"`

      - `"organization_admin"`

      - `"organization_capability"`

      - `"organization_share"`

      - `"owner"`

      - `"unspecified"`

    - `created_at: optional string`

      When this activity occurred.

      format: date-time

    - `organization_id: optional string or null`

      Organization ID this activity is associated with

    - `organization_uuid: optional string or null`

      Organization UUID where the activity occurred. Null when the activity is not tied to an organization (for example, login and logout events or calls to the Compliance API).

    - `role: optional string or null`

      Role granted to the member (full, view_triage, or view); omitted for revocations

  - `ClaudeCodeSecurityScanProjectUpdated object`

    A Claude Code Security scan project was archived, unarchived, created, or migrated to a new product experience, or a user paused the project's scheduled scanning, unpaused it, lifted a billing pause on it, or changed the project's settings.

    - `type: optional "claude_code_security_scan_project_updated"`

      default: claude_code_security_scan_project_updated

    - `action: "archived" or "billing_pause_lifted" or "created" or 7 more`

      The state change applied to the scan project.

      - `"archived"`

      - `"billing_pause_lifted"`

      - `"created"`

      - `"migrated"`

      - `"paused"`

      - `"resumed"`

      - `"settings_updated"`

      - `"unarchived"`

      - `"unpaused"`

      - `"unspecified"`

    - `actor: APIActor or UserActor or UnauthenticatedUserActor or 9 more`

      - `APIActor object`

        - `type: optional "api_actor"`

          default: api_actor

        - `api_key_id: string`

        - `ip_address: string`

        - `user_agent: string`

      - `UserActor object`

        - `type: optional "user_actor"`

          default: user_actor

        - `email_address: string`

          format: email

        - `ip_address: string`

        - `user_agent: string`

        - `user_id: string`

      - `UnauthenticatedUserActor object`

        - `type: optional "unauthenticated_user_actor"`

          default: unauthenticated_user_actor

        - `ip_address: string`

        - `user_agent: string`

        - `unauthenticated_email_address: optional string or null`

          format: email

      - `AnthropicActor object`

        - `type: optional "anthropic_actor"`

          default: anthropic_actor

        - `email_address: optional string or null`

          format: email

      - `SystemActor object`

        Automated background processing performed by Anthropic systems, acting
        without a user or customer credential.

        - `type: optional "system_actor"`

          default: system_actor

        - `service: optional string or null`

          Name of the automated process that performed the action, when known.

      - `AgentActor object`

        An agent acting under its own identity rather than a user's.

        - `type: optional "agent_actor"`

          default: agent_actor

        - `agent_id: string`

          The agent's ID, such as "cagt_01HX...".

      - `AdminAPIKeyActor object`

        - `type: optional "admin_api_key_actor"`

          default: admin_api_key_actor

        - `admin_api_key_id: string`

        - `ip_address: string`

        - `user_agent: string`

      - `ServiceAccountActor object`

        - `type: optional "service_account_actor"`

          default: service_account_actor

        - `ip_address: string`

        - `service_account_id: string`

        - `user_agent: string`

      - `ScimDirectorySyncActor object`

        - `type: optional "scim_directory_sync_actor"`

          default: scim_directory_sync_actor

        - `directory_id: string`

        - `workos_event_id: string`

        - `idp_connection_type: optional string or null`

      - `FederatedIdentityActor object`

        A federated external workload authenticated via a verified OIDC token.

        Carries the verified issuer, subject, and audience claims from the
        presented JWT.

        - `type: optional "federated_identity_actor"`

          default: federated_identity_actor

        - `issuer: string`

        - `subject: string`

        - `audience: optional array of string`

        - `ip_address: optional string or null`

        - `user_agent: optional string or null`

      - `FederatedActor object`

        An external identity asserted by a trusted provider — a cloud-provider
        gateway or a customer-registered federation issuer — acting without an
        Anthropic-provisioned account or service account.

        - `type: optional "federated_actor"`

          default: federated_actor

        - `provider: Aws or Azure or Gcp or Oidc`

          - `Aws object`

            Asserting party: the AWS account the organization is bound to.

            - `type: optional "aws"`

              default: aws

            - `account_id: string`

            - `signed_principal: string`

              The AWS-signed ARN of the IAM principal that requested the token.

          - `Azure object`

            Asserting party: the Azure subscription the organization is bound to.

            - `type: optional "azure"`

              default: azure

            - `subscription_id: string`

          - `Gcp object`

            Asserting party: the GCP project the organization is bound to.

            - `type: optional "gcp"`

              default: gcp

            - `project_number: string`

          - `Oidc object`

            Asserting party: a customer-registered OIDC federation issuer.

            - `type: optional "oidc"`

              default: oidc

            - `issuer: optional string or null`

              The federation issuer's URL. Null when the presented credential failed verification.

        - `ip_address: optional string or null`

        - `subject: optional string or null`

          The provider's verified identifier for the caller; its form depends on the provider.

        - `user_agent: optional string or null`

      - `AttestedDeviceActor object`

        An attested mobile device authenticated via Apple App Attest.

        - `type: optional "attested_device_actor"`

          default: attested_device_actor

        - `external_client_id: string`

        - `kid_hash: string`

        - `ip_address: optional string or null`

        - `user_agent: optional string or null`

    - `scan_project_id: string`

      Tagged ID of the scan project

    - `id: optional string`

      Unique identifier for the activity e.g. 'activity_abcd1234'

    - `access_via: optional "member" or "organization_admin" or "organization_capability" or 3 more or null`

      How the actor was authorized to make this change: "owner" (the scan project's owner), "member" (an individually added member), "organization_share" (the project is shared with the actor's organization), "organization_admin" (an administrator of the organization's security scanning), or "organization_capability" (one of the organization's all-projects capabilities, such as "Manage all projects", which apply to every project in their workspace). Absent when no project relationship was involved (the project's creation, or an automated change); events recorded before this field was introduced omit it.

      - `"member"`

      - `"organization_admin"`

      - `"organization_capability"`

      - `"organization_share"`

      - `"owner"`

      - `"unspecified"`

    - `created_at: optional string`

      When this activity occurred.

      format: date-time

    - `organization_id: optional string or null`

      Organization ID this activity is associated with

    - `organization_uuid: optional string or null`

      Organization UUID where the activity occurred. Null when the activity is not tied to an organization (for example, login and logout events or calls to the Compliance API).

    - `updated_fields: optional array of string`

      The settings that changed, e.g. "scan_effort". Empty unless the action is "settings_updated".

  - `ClaudeCodeSecurityScanProjectVisibilityUpdated object`

    A Claude Code Security scan project was shared with the organization or made private.

    - `type: optional "claude_code_security_scan_project_visibility_updated"`

      default: claude_code_security_scan_project_visibility_updated

    - `action: "shared" or "unshared" or "unspecified"`

      Whether the project was shared with the organization or made private

      - `"shared"`

      - `"unshared"`

      - `"unspecified"`

    - `actor: APIActor or UserActor or UnauthenticatedUserActor or 9 more`

      - `APIActor object`

        - `type: optional "api_actor"`

          default: api_actor

        - `api_key_id: string`

        - `ip_address: string`

        - `user_agent: string`

      - `UserActor object`

        - `type: optional "user_actor"`

          default: user_actor

        - `email_address: string`

          format: email

        - `ip_address: string`

        - `user_agent: string`

        - `user_id: string`

      - `UnauthenticatedUserActor object`

        - `type: optional "unauthenticated_user_actor"`

          default: unauthenticated_user_actor

        - `ip_address: string`

        - `user_agent: string`

        - `unauthenticated_email_address: optional string or null`

          format: email

      - `AnthropicActor object`

        - `type: optional "anthropic_actor"`

          default: anthropic_actor

        - `email_address: optional string or null`

          format: email

      - `SystemActor object`

        Automated background processing performed by Anthropic systems, acting
        without a user or customer credential.

        - `type: optional "system_actor"`

          default: system_actor

        - `service: optional string or null`

          Name of the automated process that performed the action, when known.

      - `AgentActor object`

        An agent acting under its own identity rather than a user's.

        - `type: optional "agent_actor"`

          default: agent_actor

        - `agent_id: string`

          The agent's ID, such as "cagt_01HX...".

      - `AdminAPIKeyActor object`

        - `type: optional "admin_api_key_actor"`

          default: admin_api_key_actor

        - `admin_api_key_id: string`

        - `ip_address: string`

        - `user_agent: string`

      - `ServiceAccountActor object`

        - `type: optional "service_account_actor"`

          default: service_account_actor

        - `ip_address: string`

        - `service_account_id: string`

        - `user_agent: string`

      - `ScimDirectorySyncActor object`

        - `type: optional "scim_directory_sync_actor"`

          default: scim_directory_sync_actor

        - `directory_id: string`

        - `workos_event_id: string`

        - `idp_connection_type: optional string or null`

      - `FederatedIdentityActor object`

        A federated external workload authenticated via a verified OIDC token.

        Carries the verified issuer, subject, and audience claims from the
        presented JWT.

        - `type: optional "federated_identity_actor"`

          default: federated_identity_actor

        - `issuer: string`

        - `subject: string`

        - `audience: optional array of string`

        - `ip_address: optional string or null`

        - `user_agent: optional string or null`

      - `FederatedActor object`

        An external identity asserted by a trusted provider — a cloud-provider
        gateway or a customer-registered federation issuer — acting without an
        Anthropic-provisioned account or service account.

        - `type: optional "federated_actor"`

          default: federated_actor

        - `provider: Aws or Azure or Gcp or Oidc`

          - `Aws object`

            Asserting party: the AWS account the organization is bound to.

            - `type: optional "aws"`

              default: aws

            - `account_id: string`

            - `signed_principal: string`

              The AWS-signed ARN of the IAM principal that requested the token.

          - `Azure object`

            Asserting party: the Azure subscription the organization is bound to.

            - `type: optional "azure"`

              default: azure

            - `subscription_id: string`

          - `Gcp object`

            Asserting party: the GCP project the organization is bound to.

            - `type: optional "gcp"`

              default: gcp

            - `project_number: string`

          - `Oidc object`

            Asserting party: a customer-registered OIDC federation issuer.

            - `type: optional "oidc"`

              default: oidc

            - `issuer: optional string or null`

              The federation issuer's URL. Null when the presented credential failed verification.

        - `ip_address: optional string or null`

        - `subject: optional string or null`

          The provider's verified identifier for the caller; its form depends on the provider.

        - `user_agent: optional string or null`

      - `AttestedDeviceActor object`

        An attested mobile device authenticated via Apple App Attest.

        - `type: optional "attested_device_actor"`

          default: attested_device_actor

        - `external_client_id: string`

        - `kid_hash: string`

        - `ip_address: optional string or null`

        - `user_agent: optional string or null`

    - `scan_project_id: string`

      Tagged ID of the scan project

    - `id: optional string`

      Unique identifier for the activity e.g. 'activity_abcd1234'

    - `access_level: optional string or null`

      Access level granted to organization members (read_only or full); only set when shared

    - `access_via: optional "member" or "organization_admin" or "organization_capability" or 3 more or null`

      How the actor was authorized to make this change: "owner" (the scan project's owner), "member" (an individually added member), "organization_share" (the project is shared with the actor's organization), "organization_admin" (an administrator of the organization's security scanning), or "organization_capability" (one of the organization's all-projects capabilities, such as "Manage all projects", which apply to every project in their workspace). Absent when no project relationship was involved (for example, an automated change); events recorded before this field was introduced omit it.

      - `"member"`

      - `"organization_admin"`

      - `"organization_capability"`

      - `"organization_share"`

      - `"owner"`

      - `"unspecified"`

    - `created_at: optional string`

      When this activity occurred.

      format: date-time

    - `organization_id: optional string or null`

      Organization ID this activity is associated with

    - `organization_uuid: optional string or null`

      Organization UUID where the activity occurred. Null when the activity is not tied to an organization (for example, login and logout events or calls to the Compliance API).

  - `ClaudeCodeSecurityScanRunUpdated object`

    A single Claude Code Security scan run was archived, unarchived, or resumed after a billing pause.

    - `type: optional "claude_code_security_scan_run_updated"`

      default: claude_code_security_scan_run_updated

    - `action: "archived" or "created" or "migrated" or 3 more`

      The state change applied to the scan run

      - `"archived"`

      - `"created"`

      - `"migrated"`

      - `"resumed"`

      - `"unarchived"`

      - `"unspecified"`

    - `actor: APIActor or UserActor or UnauthenticatedUserActor or 9 more`

      - `APIActor object`

        - `type: optional "api_actor"`

          default: api_actor

        - `api_key_id: string`

        - `ip_address: string`

        - `user_agent: string`

      - `UserActor object`

        - `type: optional "user_actor"`

          default: user_actor

        - `email_address: string`

          format: email

        - `ip_address: string`

        - `user_agent: string`

        - `user_id: string`

      - `UnauthenticatedUserActor object`

        - `type: optional "unauthenticated_user_actor"`

          default: unauthenticated_user_actor

        - `ip_address: string`

        - `user_agent: string`

        - `unauthenticated_email_address: optional string or null`

          format: email

      - `AnthropicActor object`

        - `type: optional "anthropic_actor"`

          default: anthropic_actor

        - `email_address: optional string or null`

          format: email

      - `SystemActor object`

        Automated background processing performed by Anthropic systems, acting
        without a user or customer credential.

        - `type: optional "system_actor"`

          default: system_actor

        - `service: optional string or null`

          Name of the automated process that performed the action, when known.

      - `AgentActor object`

        An agent acting under its own identity rather than a user's.

        - `type: optional "agent_actor"`

          default: agent_actor

        - `agent_id: string`

          The agent's ID, such as "cagt_01HX...".

      - `AdminAPIKeyActor object`

        - `type: optional "admin_api_key_actor"`

          default: admin_api_key_actor

        - `admin_api_key_id: string`

        - `ip_address: string`

        - `user_agent: string`

      - `ServiceAccountActor object`

        - `type: optional "service_account_actor"`

          default: service_account_actor

        - `ip_address: string`

        - `service_account_id: string`

        - `user_agent: string`

      - `ScimDirectorySyncActor object`

        - `type: optional "scim_directory_sync_actor"`

          default: scim_directory_sync_actor

        - `directory_id: string`

        - `workos_event_id: string`

        - `idp_connection_type: optional string or null`

      - `FederatedIdentityActor object`

        A federated external workload authenticated via a verified OIDC token.

        Carries the verified issuer, subject, and audience claims from the
        presented JWT.

        - `type: optional "federated_identity_actor"`

          default: federated_identity_actor

        - `issuer: string`

        - `subject: string`

        - `audience: optional array of string`

        - `ip_address: optional string or null`

        - `user_agent: optional string or null`

      - `FederatedActor object`

        An external identity asserted by a trusted provider — a cloud-provider
        gateway or a customer-registered federation issuer — acting without an
        Anthropic-provisioned account or service account.

        - `type: optional "federated_actor"`

          default: federated_actor

        - `provider: Aws or Azure or Gcp or Oidc`

          - `Aws object`

            Asserting party: the AWS account the organization is bound to.

            - `type: optional "aws"`

              default: aws

            - `account_id: string`

            - `signed_principal: string`

              The AWS-signed ARN of the IAM principal that requested the token.

          - `Azure object`

            Asserting party: the Azure subscription the organization is bound to.

            - `type: optional "azure"`

              default: azure

            - `subscription_id: string`

          - `Gcp object`

            Asserting party: the GCP project the organization is bound to.

            - `type: optional "gcp"`

              default: gcp

            - `project_number: string`

          - `Oidc object`

            Asserting party: a customer-registered OIDC federation issuer.

            - `type: optional "oidc"`

              default: oidc

            - `issuer: optional string or null`

              The federation issuer's URL. Null when the presented credential failed verification.

        - `ip_address: optional string or null`

        - `subject: optional string or null`

          The provider's verified identifier for the caller; its form depends on the provider.

        - `user_agent: optional string or null`

      - `AttestedDeviceActor object`

        An attested mobile device authenticated via Apple App Attest.

        - `type: optional "attested_device_actor"`

          default: attested_device_actor

        - `external_client_id: string`

        - `kid_hash: string`

        - `ip_address: optional string or null`

        - `user_agent: optional string or null`

    - `scan_id: string`

      Tagged ID of the scan the request named — for archive/unarchive any scan in the run, not necessarily its canonical (run_index=0) scan; for resume, the paused scan

    - `id: optional string`

      Unique identifier for the activity e.g. 'activity_abcd1234'

    - `created_at: optional string`

      When this activity occurred.

      format: date-time

    - `organization_id: optional string or null`

      Organization ID this activity is associated with

    - `organization_uuid: optional string or null`

      Organization UUID where the activity occurred. Null when the activity is not tied to an organization (for example, login and logout events or calls to the Compliance API).

  - `ClaudeCodeSecurityScanScheduleDeleted object`

    A recurring scan schedule was deleted for a Claude Code Security project.

    - `type: optional "claude_code_security_scan_schedule_deleted"`

      default: claude_code_security_scan_schedule_deleted

    - `actor: APIActor or UserActor or UnauthenticatedUserActor or 9 more`

      - `APIActor object`

        - `type: optional "api_actor"`

          default: api_actor

        - `api_key_id: string`

        - `ip_address: string`

        - `user_agent: string`

      - `UserActor object`

        - `type: optional "user_actor"`

          default: user_actor

        - `email_address: string`

          format: email

        - `ip_address: string`

        - `user_agent: string`

        - `user_id: string`

      - `UnauthenticatedUserActor object`

        - `type: optional "unauthenticated_user_actor"`

          default: unauthenticated_user_actor

        - `ip_address: string`

        - `user_agent: string`

        - `unauthenticated_email_address: optional string or null`

          format: email

      - `AnthropicActor object`

        - `type: optional "anthropic_actor"`

          default: anthropic_actor

        - `email_address: optional string or null`

          format: email

      - `SystemActor object`

        Automated background processing performed by Anthropic systems, acting
        without a user or customer credential.

        - `type: optional "system_actor"`

          default: system_actor

        - `service: optional string or null`

          Name of the automated process that performed the action, when known.

      - `AgentActor object`

        An agent acting under its own identity rather than a user's.

        - `type: optional "agent_actor"`

          default: agent_actor

        - `agent_id: string`

          The agent's ID, such as "cagt_01HX...".

      - `AdminAPIKeyActor object`

        - `type: optional "admin_api_key_actor"`

          default: admin_api_key_actor

        - `admin_api_key_id: string`

        - `ip_address: string`

        - `user_agent: string`

      - `ServiceAccountActor object`

        - `type: optional "service_account_actor"`

          default: service_account_actor

        - `ip_address: string`

        - `service_account_id: string`

        - `user_agent: string`

      - `ScimDirectorySyncActor object`

        - `type: optional "scim_directory_sync_actor"`

          default: scim_directory_sync_actor

        - `directory_id: string`

        - `workos_event_id: string`

        - `idp_connection_type: optional string or null`

      - `FederatedIdentityActor object`

        A federated external workload authenticated via a verified OIDC token.

        Carries the verified issuer, subject, and audience claims from the
        presented JWT.

        - `type: optional "federated_identity_actor"`

          default: federated_identity_actor

        - `issuer: string`

        - `subject: string`

        - `audience: optional array of string`

        - `ip_address: optional string or null`

        - `user_agent: optional string or null`

      - `FederatedActor object`

        An external identity asserted by a trusted provider — a cloud-provider
        gateway or a customer-registered federation issuer — acting without an
        Anthropic-provisioned account or service account.

        - `type: optional "federated_actor"`

          default: federated_actor

        - `provider: Aws or Azure or Gcp or Oidc`

          - `Aws object`

            Asserting party: the AWS account the organization is bound to.

            - `type: optional "aws"`

              default: aws

            - `account_id: string`

            - `signed_principal: string`

              The AWS-signed ARN of the IAM principal that requested the token.

          - `Azure object`

            Asserting party: the Azure subscription the organization is bound to.

            - `type: optional "azure"`

              default: azure

            - `subscription_id: string`

          - `Gcp object`

            Asserting party: the GCP project the organization is bound to.

            - `type: optional "gcp"`

              default: gcp

            - `project_number: string`

          - `Oidc object`

            Asserting party: a customer-registered OIDC federation issuer.

            - `type: optional "oidc"`

              default: oidc

            - `issuer: optional string or null`

              The federation issuer's URL. Null when the presented credential failed verification.

        - `ip_address: optional string or null`

        - `subject: optional string or null`

          The provider's verified identifier for the caller; its form depends on the provider.

        - `user_agent: optional string or null`

      - `AttestedDeviceActor object`

        An attested mobile device authenticated via Apple App Attest.

        - `type: optional "attested_device_actor"`

          default: attested_device_actor

        - `external_client_id: string`

        - `kid_hash: string`

        - `ip_address: optional string or null`

        - `user_agent: optional string or null`

    - `scan_project_id: string`

      Tagged ID of the scan project

    - `id: optional string`

      Unique identifier for the activity e.g. 'activity_abcd1234'

    - `created_at: optional string`

      When this activity occurred.

      format: date-time

    - `organization_id: optional string or null`

      Organization ID this activity is associated with

    - `organization_uuid: optional string or null`

      Organization UUID where the activity occurred. Null when the activity is not tied to an organization (for example, login and logout events or calls to the Compliance API).

  - `ClaudeCodeSecurityScanScheduleUpdated object`

    A recurring scan schedule was set or replaced for a Claude Code Security project.

    - `type: optional "claude_code_security_scan_schedule_updated"`

      default: claude_code_security_scan_schedule_updated

    - `actor: APIActor or UserActor or UnauthenticatedUserActor or 9 more`

      - `APIActor object`

        - `type: optional "api_actor"`

          default: api_actor

        - `api_key_id: string`

        - `ip_address: string`

        - `user_agent: string`

      - `UserActor object`

        - `type: optional "user_actor"`

          default: user_actor

        - `email_address: string`

          format: email

        - `ip_address: string`

        - `user_agent: string`

        - `user_id: string`

      - `UnauthenticatedUserActor object`

        - `type: optional "unauthenticated_user_actor"`

          default: unauthenticated_user_actor

        - `ip_address: string`

        - `user_agent: string`

        - `unauthenticated_email_address: optional string or null`

          format: email

      - `AnthropicActor object`

        - `type: optional "anthropic_actor"`

          default: anthropic_actor

        - `email_address: optional string or null`

          format: email

      - `SystemActor object`

        Automated background processing performed by Anthropic systems, acting
        without a user or customer credential.

        - `type: optional "system_actor"`

          default: system_actor

        - `service: optional string or null`

          Name of the automated process that performed the action, when known.

      - `AgentActor object`

        An agent acting under its own identity rather than a user's.

        - `type: optional "agent_actor"`

          default: agent_actor

        - `agent_id: string`

          The agent's ID, such as "cagt_01HX...".

      - `AdminAPIKeyActor object`

        - `type: optional "admin_api_key_actor"`

          default: admin_api_key_actor

        - `admin_api_key_id: string`

        - `ip_address: string`

        - `user_agent: string`

      - `ServiceAccountActor object`

        - `type: optional "service_account_actor"`

          default: service_account_actor

        - `ip_address: string`

        - `service_account_id: string`

        - `user_agent: string`

      - `ScimDirectorySyncActor object`

        - `type: optional "scim_directory_sync_actor"`

          default: scim_directory_sync_actor

        - `directory_id: string`

        - `workos_event_id: string`

        - `idp_connection_type: optional string or null`

      - `FederatedIdentityActor object`

        A federated external workload authenticated via a verified OIDC token.

        Carries the verified issuer, subject, and audience claims from the
        presented JWT.

        - `type: optional "federated_identity_actor"`

          default: federated_identity_actor

        - `issuer: string`

        - `subject: string`

        - `audience: optional array of string`

        - `ip_address: optional string or null`

        - `user_agent: optional string or null`

      - `FederatedActor object`

        An external identity asserted by a trusted provider — a cloud-provider
        gateway or a customer-registered federation issuer — acting without an
        Anthropic-provisioned account or service account.

        - `type: optional "federated_actor"`

          default: federated_actor

        - `provider: Aws or Azure or Gcp or Oidc`

          - `Aws object`

            Asserting party: the AWS account the organization is bound to.

            - `type: optional "aws"`

              default: aws

            - `account_id: string`

            - `signed_principal: string`

              The AWS-signed ARN of the IAM principal that requested the token.

          - `Azure object`

            Asserting party: the Azure subscription the organization is bound to.

            - `type: optional "azure"`

              default: azure

            - `subscription_id: string`

          - `Gcp object`

            Asserting party: the GCP project the organization is bound to.

            - `type: optional "gcp"`

              default: gcp

            - `project_number: string`

          - `Oidc object`

            Asserting party: a customer-registered OIDC federation issuer.

            - `type: optional "oidc"`

              default: oidc

            - `issuer: optional string or null`

              The federation issuer's URL. Null when the presented credential failed verification.

        - `ip_address: optional string or null`

        - `subject: optional string or null`

          The provider's verified identifier for the caller; its form depends on the provider.

        - `user_agent: optional string or null`

      - `AttestedDeviceActor object`

        An attested mobile device authenticated via Apple App Attest.

        - `type: optional "attested_device_actor"`

          default: attested_device_actor

        - `external_client_id: string`

        - `kid_hash: string`

        - `ip_address: optional string or null`

        - `user_agent: optional string or null`

    - `cadence: string`

    - `scan_project_id: string`

      Tagged ID of the scan project

    - `id: optional string`

      Unique identifier for the activity e.g. 'activity_abcd1234'

    - `created_at: optional string`

      When this activity occurred.

      format: date-time

    - `organization_id: optional string or null`

      Organization ID this activity is associated with

    - `organization_uuid: optional string or null`

      Organization UUID where the activity occurred. Null when the activity is not tied to an organization (for example, login and logout events or calls to the Compliance API).

  - `ClaudeCodeSecurityVulnerabilityDeleted object`

    A Claude Code Security vulnerability finding was permanently deleted.

    - `type: optional "claude_code_security_vulnerability_deleted"`

      default: claude_code_security_vulnerability_deleted

    - `actor: APIActor or UserActor or UnauthenticatedUserActor or 9 more`

      - `APIActor object`

        - `type: optional "api_actor"`

          default: api_actor

        - `api_key_id: string`

        - `ip_address: string`

        - `user_agent: string`

      - `UserActor object`

        - `type: optional "user_actor"`

          default: user_actor

        - `email_address: string`

          format: email

        - `ip_address: string`

        - `user_agent: string`

        - `user_id: string`

      - `UnauthenticatedUserActor object`

        - `type: optional "unauthenticated_user_actor"`

          default: unauthenticated_user_actor

        - `ip_address: string`

        - `user_agent: string`

        - `unauthenticated_email_address: optional string or null`

          format: email

      - `AnthropicActor object`

        - `type: optional "anthropic_actor"`

          default: anthropic_actor

        - `email_address: optional string or null`

          format: email

      - `SystemActor object`

        Automated background processing performed by Anthropic systems, acting
        without a user or customer credential.

        - `type: optional "system_actor"`

          default: system_actor

        - `service: optional string or null`

          Name of the automated process that performed the action, when known.

      - `AgentActor object`

        An agent acting under its own identity rather than a user's.

        - `type: optional "agent_actor"`

          default: agent_actor

        - `agent_id: string`

          The agent's ID, such as "cagt_01HX...".

      - `AdminAPIKeyActor object`

        - `type: optional "admin_api_key_actor"`

          default: admin_api_key_actor

        - `admin_api_key_id: string`

        - `ip_address: string`

        - `user_agent: string`

      - `ServiceAccountActor object`

        - `type: optional "service_account_actor"`

          default: service_account_actor

        - `ip_address: string`

        - `service_account_id: string`

        - `user_agent: string`

      - `ScimDirectorySyncActor object`

        - `type: optional "scim_directory_sync_actor"`

          default: scim_directory_sync_actor

        - `directory_id: string`

        - `workos_event_id: string`

        - `idp_connection_type: optional string or null`

      - `FederatedIdentityActor object`

        A federated external workload authenticated via a verified OIDC token.

        Carries the verified issuer, subject, and audience claims from the
        presented JWT.

        - `type: optional "federated_identity_actor"`

          default: federated_identity_actor

        - `issuer: string`

        - `subject: string`

        - `audience: optional array of string`

        - `ip_address: optional string or null`

        - `user_agent: optional string or null`

      - `FederatedActor object`

        An external identity asserted by a trusted provider — a cloud-provider
        gateway or a customer-registered federation issuer — acting without an
        Anthropic-provisioned account or service account.

        - `type: optional "federated_actor"`

          default: federated_actor

        - `provider: Aws or Azure or Gcp or Oidc`

          - `Aws object`

            Asserting party: the AWS account the organization is bound to.

            - `type: optional "aws"`

              default: aws

            - `account_id: string`

            - `signed_principal: string`

              The AWS-signed ARN of the IAM principal that requested the token.

          - `Azure object`

            Asserting party: the Azure subscription the organization is bound to.

            - `type: optional "azure"`

              default: azure

            - `subscription_id: string`

          - `Gcp object`

            Asserting party: the GCP project the organization is bound to.

            - `type: optional "gcp"`

              default: gcp

            - `project_number: string`

          - `Oidc object`

            Asserting party: a customer-registered OIDC federation issuer.

            - `type: optional "oidc"`

              default: oidc

            - `issuer: optional string or null`

              The federation issuer's URL. Null when the presented credential failed verification.

        - `ip_address: optional string or null`

        - `subject: optional string or null`

          The provider's verified identifier for the caller; its form depends on the provider.

        - `user_agent: optional string or null`

      - `AttestedDeviceActor object`

        An attested mobile device authenticated via Apple App Attest.

        - `type: optional "attested_device_actor"`

          default: attested_device_actor

        - `external_client_id: string`

        - `kid_hash: string`

        - `ip_address: optional string or null`

        - `user_agent: optional string or null`

    - `scan_id: string`

      Tagged ID of the scan the finding belonged to

    - `vulnerability_id: number`

      Numeric ID of the deleted finding, as shown in the product

    - `id: optional string`

      Unique identifier for the activity e.g. 'activity_abcd1234'

    - `created_at: optional string`

      When this activity occurred.

      format: date-time

    - `organization_id: optional string or null`

      Organization ID this activity is associated with

    - `organization_uuid: optional string or null`

      Organization UUID where the activity occurred. Null when the activity is not tied to an organization (for example, login and logout events or calls to the Compliance API).

  - `ClaudeCodeSecurityVulnerabilityFixSessionCreated object`

    A Claude Code remediation session was created for a Claude Code Security vulnerability finding.

    - `type: optional "claude_code_security_vulnerability_fix_session_created"`

      default: claude_code_security_vulnerability_fix_session_created

    - `actor: APIActor or UserActor or UnauthenticatedUserActor or 9 more`

      - `APIActor object`

        - `type: optional "api_actor"`

          default: api_actor

        - `api_key_id: string`

        - `ip_address: string`

        - `user_agent: string`

      - `UserActor object`

        - `type: optional "user_actor"`

          default: user_actor

        - `email_address: string`

          format: email

        - `ip_address: string`

        - `user_agent: string`

        - `user_id: string`

      - `UnauthenticatedUserActor object`

        - `type: optional "unauthenticated_user_actor"`

          default: unauthenticated_user_actor

        - `ip_address: string`

        - `user_agent: string`

        - `unauthenticated_email_address: optional string or null`

          format: email

      - `AnthropicActor object`

        - `type: optional "anthropic_actor"`

          default: anthropic_actor

        - `email_address: optional string or null`

          format: email

      - `SystemActor object`

        Automated background processing performed by Anthropic systems, acting
        without a user or customer credential.

        - `type: optional "system_actor"`

          default: system_actor

        - `service: optional string or null`

          Name of the automated process that performed the action, when known.

      - `AgentActor object`

        An agent acting under its own identity rather than a user's.

        - `type: optional "agent_actor"`

          default: agent_actor

        - `agent_id: string`

          The agent's ID, such as "cagt_01HX...".

      - `AdminAPIKeyActor object`

        - `type: optional "admin_api_key_actor"`

          default: admin_api_key_actor

        - `admin_api_key_id: string`

        - `ip_address: string`

        - `user_agent: string`

      - `ServiceAccountActor object`

        - `type: optional "service_account_actor"`

          default: service_account_actor

        - `ip_address: string`

        - `service_account_id: string`

        - `user_agent: string`

      - `ScimDirectorySyncActor object`

        - `type: optional "scim_directory_sync_actor"`

          default: scim_directory_sync_actor

        - `directory_id: string`

        - `workos_event_id: string`

        - `idp_connection_type: optional string or null`

      - `FederatedIdentityActor object`

        A federated external workload authenticated via a verified OIDC token.

        Carries the verified issuer, subject, and audience claims from the
        presented JWT.

        - `type: optional "federated_identity_actor"`

          default: federated_identity_actor

        - `issuer: string`

        - `subject: string`

        - `audience: optional array of string`

        - `ip_address: optional string or null`

        - `user_agent: optional string or null`

      - `FederatedActor object`

        An external identity asserted by a trusted provider — a cloud-provider
        gateway or a customer-registered federation issuer — acting without an
        Anthropic-provisioned account or service account.

        - `type: optional "federated_actor"`

          default: federated_actor

        - `provider: Aws or Azure or Gcp or Oidc`

          - `Aws object`

            Asserting party: the AWS account the organization is bound to.

            - `type: optional "aws"`

              default: aws

            - `account_id: string`

            - `signed_principal: string`

              The AWS-signed ARN of the IAM principal that requested the token.

          - `Azure object`

            Asserting party: the Azure subscription the organization is bound to.

            - `type: optional "azure"`

              default: azure

            - `subscription_id: string`

          - `Gcp object`

            Asserting party: the GCP project the organization is bound to.

            - `type: optional "gcp"`

              default: gcp

            - `project_number: string`

          - `Oidc object`

            Asserting party: a customer-registered OIDC federation issuer.

            - `type: optional "oidc"`

              default: oidc

            - `issuer: optional string or null`

              The federation issuer's URL. Null when the presented credential failed verification.

        - `ip_address: optional string or null`

        - `subject: optional string or null`

          The provider's verified identifier for the caller; its form depends on the provider.

        - `user_agent: optional string or null`

      - `AttestedDeviceActor object`

        An attested mobile device authenticated via Apple App Attest.

        - `type: optional "attested_device_actor"`

          default: attested_device_actor

        - `external_client_id: string`

        - `kid_hash: string`

        - `ip_address: optional string or null`

        - `user_agent: optional string or null`

    - `scan_id: string`

      Tagged ID of the scan the finding belongs to

    - `session_id: string`

      ID of the created remediation session

    - `id: optional string`

      Unique identifier for the activity e.g. 'activity_abcd1234'

    - `access_via: optional "member" or "organization_admin" or "organization_capability" or 3 more or null`

      How the actor was authorized to make this change: "owner" (the scan project's owner), "member" (an individually added member), "organization_share" (the project is shared with the actor's organization), "organization_admin" (an administrator of the organization's security scanning), or "organization_capability" (one of the organization's all-projects capabilities, such as "Manage all projects", which apply to every project in their workspace). Absent when no project relationship was involved; events recorded before this field was introduced omit it.

      - `"member"`

      - `"organization_admin"`

      - `"organization_capability"`

      - `"organization_share"`

      - `"owner"`

      - `"unspecified"`

    - `created_at: optional string`

      When this activity occurred.

      format: date-time

    - `finding_id: optional string or null`

      Tagged ID of the finding the session was created for, omitted from some events, such as those recorded before this field was introduced.

    - `organization_id: optional string or null`

      Organization ID this activity is associated with

    - `organization_uuid: optional string or null`

      Organization UUID where the activity occurred. Null when the activity is not tied to an organization (for example, login and logout events or calls to the Compliance API).

    - `scan_project_id: optional string or null`

      Tagged ID of the scan project the finding belongs to, omitted from some events, such as those recorded before this field was introduced.

  - `ClaudeCodeSecurityVulnerabilityUpdated object`

    A Claude Code Security vulnerability finding was dismissed, restored, marked fixed, or reopened.

    - `type: optional "claude_code_security_vulnerability_updated"`

      default: claude_code_security_vulnerability_updated

    - `action: "dismissed" or "fixed" or "restored" or 2 more`

      The state change applied to the finding

      - `"dismissed"`

      - `"fixed"`

      - `"restored"`

      - `"unfixed"`

      - `"unspecified"`

    - `actor: APIActor or UserActor or UnauthenticatedUserActor or 9 more`

      - `APIActor object`

        - `type: optional "api_actor"`

          default: api_actor

        - `api_key_id: string`

        - `ip_address: string`

        - `user_agent: string`

      - `UserActor object`

        - `type: optional "user_actor"`

          default: user_actor

        - `email_address: string`

          format: email

        - `ip_address: string`

        - `user_agent: string`

        - `user_id: string`

      - `UnauthenticatedUserActor object`

        - `type: optional "unauthenticated_user_actor"`

          default: unauthenticated_user_actor

        - `ip_address: string`

        - `user_agent: string`

        - `unauthenticated_email_address: optional string or null`

          format: email

      - `AnthropicActor object`

        - `type: optional "anthropic_actor"`

          default: anthropic_actor

        - `email_address: optional string or null`

          format: email

      - `SystemActor object`

        Automated background processing performed by Anthropic systems, acting
        without a user or customer credential.

        - `type: optional "system_actor"`

          default: system_actor

        - `service: optional string or null`

          Name of the automated process that performed the action, when known.

      - `AgentActor object`

        An agent acting under its own identity rather than a user's.

        - `type: optional "agent_actor"`

          default: agent_actor

        - `agent_id: string`

          The agent's ID, such as "cagt_01HX...".

      - `AdminAPIKeyActor object`

        - `type: optional "admin_api_key_actor"`

          default: admin_api_key_actor

        - `admin_api_key_id: string`

        - `ip_address: string`

        - `user_agent: string`

      - `ServiceAccountActor object`

        - `type: optional "service_account_actor"`

          default: service_account_actor

        - `ip_address: string`

        - `service_account_id: string`

        - `user_agent: string`

      - `ScimDirectorySyncActor object`

        - `type: optional "scim_directory_sync_actor"`

          default: scim_directory_sync_actor

        - `directory_id: string`

        - `workos_event_id: string`

        - `idp_connection_type: optional string or null`

      - `FederatedIdentityActor object`

        A federated external workload authenticated via a verified OIDC token.

        Carries the verified issuer, subject, and audience claims from the
        presented JWT.

        - `type: optional "federated_identity_actor"`

          default: federated_identity_actor

        - `issuer: string`

        - `subject: string`

        - `audience: optional array of string`

        - `ip_address: optional string or null`

        - `user_agent: optional string or null`

      - `FederatedActor object`

        An external identity asserted by a trusted provider — a cloud-provider
        gateway or a customer-registered federation issuer — acting without an
        Anthropic-provisioned account or service account.

        - `type: optional "federated_actor"`

          default: federated_actor

        - `provider: Aws or Azure or Gcp or Oidc`

          - `Aws object`

            Asserting party: the AWS account the organization is bound to.

            - `type: optional "aws"`

              default: aws

            - `account_id: string`

            - `signed_principal: string`

              The AWS-signed ARN of the IAM principal that requested the token.

          - `Azure object`

            Asserting party: the Azure subscription the organization is bound to.

            - `type: optional "azure"`

              default: azure

            - `subscription_id: string`

          - `Gcp object`

            Asserting party: the GCP project the organization is bound to.

            - `type: optional "gcp"`

              default: gcp

            - `project_number: string`

          - `Oidc object`

            Asserting party: a customer-registered OIDC federation issuer.

            - `type: optional "oidc"`

              default: oidc

            - `issuer: optional string or null`

              The federation issuer's URL. Null when the presented credential failed verification.

        - `ip_address: optional string or null`

        - `subject: optional string or null`

          The provider's verified identifier for the caller; its form depends on the provider.

        - `user_agent: optional string or null`

      - `AttestedDeviceActor object`

        An attested mobile device authenticated via Apple App Attest.

        - `type: optional "attested_device_actor"`

          default: attested_device_actor

        - `external_client_id: string`

        - `kid_hash: string`

        - `ip_address: optional string or null`

        - `user_agent: optional string or null`

    - `scan_id: string`

      Tagged ID of the scan the finding belongs to

    - `id: optional string`

      Unique identifier for the activity e.g. 'activity_abcd1234'

    - `created_at: optional string`

      When this activity occurred.

      format: date-time

    - `dismissal_reason: optional string or null`

      The categorized dismissal reason (only set when the finding was dismissed)

    - `organization_id: optional string or null`

      Organization ID this activity is associated with

    - `organization_uuid: optional string or null`

      Organization UUID where the activity occurred. Null when the activity is not tied to an organization (for example, login and logout events or calls to the Compliance API).

  - `ClaudeCodeSecurityWebhookCreated object`

    A Claude Code Security outbound webhook was created.

    - `type: optional "claude_code_security_webhook_created"`

      default: claude_code_security_webhook_created

    - `actor: APIActor or UserActor or UnauthenticatedUserActor or 9 more`

      - `APIActor object`

        - `type: optional "api_actor"`

          default: api_actor

        - `api_key_id: string`

        - `ip_address: string`

        - `user_agent: string`

      - `UserActor object`

        - `type: optional "user_actor"`

          default: user_actor

        - `email_address: string`

          format: email

        - `ip_address: string`

        - `user_agent: string`

        - `user_id: string`

      - `UnauthenticatedUserActor object`

        - `type: optional "unauthenticated_user_actor"`

          default: unauthenticated_user_actor

        - `ip_address: string`

        - `user_agent: string`

        - `unauthenticated_email_address: optional string or null`

          format: email

      - `AnthropicActor object`

        - `type: optional "anthropic_actor"`

          default: anthropic_actor

        - `email_address: optional string or null`

          format: email

      - `SystemActor object`

        Automated background processing performed by Anthropic systems, acting
        without a user or customer credential.

        - `type: optional "system_actor"`

          default: system_actor

        - `service: optional string or null`

          Name of the automated process that performed the action, when known.

      - `AgentActor object`

        An agent acting under its own identity rather than a user's.

        - `type: optional "agent_actor"`

          default: agent_actor

        - `agent_id: string`

          The agent's ID, such as "cagt_01HX...".

      - `AdminAPIKeyActor object`

        - `type: optional "admin_api_key_actor"`

          default: admin_api_key_actor

        - `admin_api_key_id: string`

        - `ip_address: string`

        - `user_agent: string`

      - `ServiceAccountActor object`

        - `type: optional "service_account_actor"`

          default: service_account_actor

        - `ip_address: string`

        - `service_account_id: string`

        - `user_agent: string`

      - `ScimDirectorySyncActor object`

        - `type: optional "scim_directory_sync_actor"`

          default: scim_directory_sync_actor

        - `directory_id: string`

        - `workos_event_id: string`

        - `idp_connection_type: optional string or null`

      - `FederatedIdentityActor object`

        A federated external workload authenticated via a verified OIDC token.

        Carries the verified issuer, subject, and audience claims from the
        presented JWT.

        - `type: optional "federated_identity_actor"`

          default: federated_identity_actor

        - `issuer: string`

        - `subject: string`

        - `audience: optional array of string`

        - `ip_address: optional string or null`

        - `user_agent: optional string or null`

      - `FederatedActor object`

        An external identity asserted by a trusted provider — a cloud-provider
        gateway or a customer-registered federation issuer — acting without an
        Anthropic-provisioned account or service account.

        - `type: optional "federated_actor"`

          default: federated_actor

        - `provider: Aws or Azure or Gcp or Oidc`

          - `Aws object`

            Asserting party: the AWS account the organization is bound to.

            - `type: optional "aws"`

              default: aws

            - `account_id: string`

            - `signed_principal: string`

              The AWS-signed ARN of the IAM principal that requested the token.

          - `Azure object`

            Asserting party: the Azure subscription the organization is bound to.

            - `type: optional "azure"`

              default: azure

            - `subscription_id: string`

          - `Gcp object`

            Asserting party: the GCP project the organization is bound to.

            - `type: optional "gcp"`

              default: gcp

            - `project_number: string`

          - `Oidc object`

            Asserting party: a customer-registered OIDC federation issuer.

            - `type: optional "oidc"`

              default: oidc

            - `issuer: optional string or null`

              The federation issuer's URL. Null when the presented credential failed verification.

        - `ip_address: optional string or null`

        - `subject: optional string or null`

          The provider's verified identifier for the caller; its form depends on the provider.

        - `user_agent: optional string or null`

      - `AttestedDeviceActor object`

        An attested mobile device authenticated via Apple App Attest.

        - `type: optional "attested_device_actor"`

          default: attested_device_actor

        - `external_client_id: string`

        - `kid_hash: string`

        - `ip_address: optional string or null`

        - `user_agent: optional string or null`

    - `url: string`

    - `webhook_id: string`

      Tagged ID of the webhook

    - `id: optional string`

      Unique identifier for the activity e.g. 'activity_abcd1234'

    - `created_at: optional string`

      When this activity occurred.

      format: date-time

    - `organization_id: optional string or null`

      Organization ID this activity is associated with

    - `organization_uuid: optional string or null`

      Organization UUID where the activity occurred. Null when the activity is not tied to an organization (for example, login and logout events or calls to the Compliance API).

    - `scan_project_id: optional string or null`

      Tagged ID of the scan project (null for organization-wide webhooks)

    - `scope: optional "all" or "organization_shared_projects" or "single_project" or "unspecified" or null`

      Which scan projects in its workspace the webhook covers: "single_project" (the one in scan_project_id, shared or private), "organization_shared_projects" (any project while it is shared with the organization), or "all" (any project, shared or private). This setting can't be changed later. Absent on records written before this field was introduced.

      - `"all"`

      - `"organization_shared_projects"`

      - `"single_project"`

      - `"unspecified"`

  - `ClaudeCodeSecurityWebhookDeleted object`

    A Claude Code Security outbound webhook was deleted.

    - `type: optional "claude_code_security_webhook_deleted"`

      default: claude_code_security_webhook_deleted

    - `actor: APIActor or UserActor or UnauthenticatedUserActor or 9 more`

      - `APIActor object`

        - `type: optional "api_actor"`

          default: api_actor

        - `api_key_id: string`

        - `ip_address: string`

        - `user_agent: string`

      - `UserActor object`

        - `type: optional "user_actor"`

          default: user_actor

        - `email_address: string`

          format: email

        - `ip_address: string`

        - `user_agent: string`

        - `user_id: string`

      - `UnauthenticatedUserActor object`

        - `type: optional "unauthenticated_user_actor"`

          default: unauthenticated_user_actor

        - `ip_address: string`

        - `user_agent: string`

        - `unauthenticated_email_address: optional string or null`

          format: email

      - `AnthropicActor object`

        - `type: optional "anthropic_actor"`

          default: anthropic_actor

        - `email_address: optional string or null`

          format: email

      - `SystemActor object`

        Automated background processing performed by Anthropic systems, acting
        without a user or customer credential.

        - `type: optional "system_actor"`

          default: system_actor

        - `service: optional string or null`

          Name of the automated process that performed the action, when known.

      - `AgentActor object`

        An agent acting under its own identity rather than a user's.

        - `type: optional "agent_actor"`

          default: agent_actor

        - `agent_id: string`

          The agent's ID, such as "cagt_01HX...".

      - `AdminAPIKeyActor object`

        - `type: optional "admin_api_key_actor"`

          default: admin_api_key_actor

        - `admin_api_key_id: string`

        - `ip_address: string`

        - `user_agent: string`

      - `ServiceAccountActor object`

        - `type: optional "service_account_actor"`

          default: service_account_actor

        - `ip_address: string`

        - `service_account_id: string`

        - `user_agent: string`

      - `ScimDirectorySyncActor object`

        - `type: optional "scim_directory_sync_actor"`

          default: scim_directory_sync_actor

        - `directory_id: string`

        - `workos_event_id: string`

        - `idp_connection_type: optional string or null`

      - `FederatedIdentityActor object`

        A federated external workload authenticated via a verified OIDC token.

        Carries the verified issuer, subject, and audience claims from the
        presented JWT.

        - `type: optional "federated_identity_actor"`

          default: federated_identity_actor

        - `issuer: string`

        - `subject: string`

        - `audience: optional array of string`

        - `ip_address: optional string or null`

        - `user_agent: optional string or null`

      - `FederatedActor object`

        An external identity asserted by a trusted provider — a cloud-provider
        gateway or a customer-registered federation issuer — acting without an
        Anthropic-provisioned account or service account.

        - `type: optional "federated_actor"`

          default: federated_actor

        - `provider: Aws or Azure or Gcp or Oidc`

          - `Aws object`

            Asserting party: the AWS account the organization is bound to.

            - `type: optional "aws"`

              default: aws

            - `account_id: string`

            - `signed_principal: string`

              The AWS-signed ARN of the IAM principal that requested the token.

          - `Azure object`

            Asserting party: the Azure subscription the organization is bound to.

            - `type: optional "azure"`

              default: azure

            - `subscription_id: string`

          - `Gcp object`

            Asserting party: the GCP project the organization is bound to.

            - `type: optional "gcp"`

              default: gcp

            - `project_number: string`

          - `Oidc object`

            Asserting party: a customer-registered OIDC federation issuer.

            - `type: optional "oidc"`

              default: oidc

            - `issuer: optional string or null`

              The federation issuer's URL. Null when the presented credential failed verification.

        - `ip_address: optional string or null`

        - `subject: optional string or null`

          The provider's verified identifier for the caller; its form depends on the provider.

        - `user_agent: optional string or null`

      - `AttestedDeviceActor object`

        An attested mobile device authenticated via Apple App Attest.

        - `type: optional "attested_device_actor"`

          default: attested_device_actor

        - `external_client_id: string`

        - `kid_hash: string`

        - `ip_address: optional string or null`

        - `user_agent: optional string or null`

    - `webhook_id: string`

      Tagged ID of the webhook

    - `id: optional string`

      Unique identifier for the activity e.g. 'activity_abcd1234'

    - `created_at: optional string`

      When this activity occurred.

      format: date-time

    - `organization_id: optional string or null`

      Organization ID this activity is associated with

    - `organization_uuid: optional string or null`

      Organization UUID where the activity occurred. Null when the activity is not tied to an organization (for example, login and logout events or calls to the Compliance API).

    - `scan_project_id: optional string or null`

      Tagged ID of the scan project (null for organization-wide webhooks)

  - `ClaudeCodeSecurityWebhookSecretUpdated object`

    The HMAC signing secret for a Claude Code Security webhook was rotated.

    - `type: optional "claude_code_security_webhook_secret_updated"`

      default: claude_code_security_webhook_secret_updated

    - `actor: APIActor or UserActor or UnauthenticatedUserActor or 9 more`

      - `APIActor object`

        - `type: optional "api_actor"`

          default: api_actor

        - `api_key_id: string`

        - `ip_address: string`

        - `user_agent: string`

      - `UserActor object`

        - `type: optional "user_actor"`

          default: user_actor

        - `email_address: string`

          format: email

        - `ip_address: string`

        - `user_agent: string`

        - `user_id: string`

      - `UnauthenticatedUserActor object`

        - `type: optional "unauthenticated_user_actor"`

          default: unauthenticated_user_actor

        - `ip_address: string`

        - `user_agent: string`

        - `unauthenticated_email_address: optional string or null`

          format: email

      - `AnthropicActor object`

        - `type: optional "anthropic_actor"`

          default: anthropic_actor

        - `email_address: optional string or null`

          format: email

      - `SystemActor object`

        Automated background processing performed by Anthropic systems, acting
        without a user or customer credential.

        - `type: optional "system_actor"`

          default: system_actor

        - `service: optional string or null`

          Name of the automated process that performed the action, when known.

      - `AgentActor object`

        An agent acting under its own identity rather than a user's.

        - `type: optional "agent_actor"`

          default: agent_actor

        - `agent_id: string`

          The agent's ID, such as "cagt_01HX...".

      - `AdminAPIKeyActor object`

        - `type: optional "admin_api_key_actor"`

          default: admin_api_key_actor

        - `admin_api_key_id: string`

        - `ip_address: string`

        - `user_agent: string`

      - `ServiceAccountActor object`

        - `type: optional "service_account_actor"`

          default: service_account_actor

        - `ip_address: string`

        - `service_account_id: string`

        - `user_agent: string`

      - `ScimDirectorySyncActor object`

        - `type: optional "scim_directory_sync_actor"`

          default: scim_directory_sync_actor

        - `directory_id: string`

        - `workos_event_id: string`

        - `idp_connection_type: optional string or null`

      - `FederatedIdentityActor object`

        A federated external workload authenticated via a verified OIDC token.

        Carries the verified issuer, subject, and audience claims from the
        presented JWT.

        - `type: optional "federated_identity_actor"`

          default: federated_identity_actor

        - `issuer: string`

        - `subject: string`

        - `audience: optional array of string`

        - `ip_address: optional string or null`

        - `user_agent: optional string or null`

      - `FederatedActor object`

        An external identity asserted by a trusted provider — a cloud-provider
        gateway or a customer-registered federation issuer — acting without an
        Anthropic-provisioned account or service account.

        - `type: optional "federated_actor"`

          default: federated_actor

        - `provider: Aws or Azure or Gcp or Oidc`

          - `Aws object`

            Asserting party: the AWS account the organization is bound to.

            - `type: optional "aws"`

              default: aws

            - `account_id: string`

            - `signed_principal: string`

              The AWS-signed ARN of the IAM principal that requested the token.

          - `Azure object`

            Asserting party: the Azure subscription the organization is bound to.

            - `type: optional "azure"`

              default: azure

            - `subscription_id: string`

          - `Gcp object`

            Asserting party: the GCP project the organization is bound to.

            - `type: optional "gcp"`

              default: gcp

            - `project_number: string`

          - `Oidc object`

            Asserting party: a customer-registered OIDC federation issuer.

            - `type: optional "oidc"`

              default: oidc

            - `issuer: optional string or null`

              The federation issuer's URL. Null when the presented credential failed verification.

        - `ip_address: optional string or null`

        - `subject: optional string or null`

          The provider's verified identifier for the caller; its form depends on the provider.

        - `user_agent: optional string or null`

      - `AttestedDeviceActor object`

        An attested mobile device authenticated via Apple App Attest.

        - `type: optional "attested_device_actor"`

          default: attested_device_actor

        - `external_client_id: string`

        - `kid_hash: string`

        - `ip_address: optional string or null`

        - `user_agent: optional string or null`

    - `webhook_id: string`

      Tagged ID of the webhook

    - `id: optional string`

      Unique identifier for the activity e.g. 'activity_abcd1234'

    - `created_at: optional string`

      When this activity occurred.

      format: date-time

    - `organization_id: optional string or null`

      Organization ID this activity is associated with

    - `organization_uuid: optional string or null`

      Organization UUID where the activity occurred. Null when the activity is not tied to an organization (for example, login and logout events or calls to the Compliance API).

    - `scan_project_id: optional string or null`

      Tagged ID of the scan project (null for organization-wide webhooks)

  - `ClaudeCodeSecurityWebhookUpdated object`

    A Claude Code Security outbound webhook was updated.

    - `type: optional "claude_code_security_webhook_updated"`

      default: claude_code_security_webhook_updated

    - `actor: APIActor or UserActor or UnauthenticatedUserActor or 9 more`

      - `APIActor object`

        - `type: optional "api_actor"`

          default: api_actor

        - `api_key_id: string`

        - `ip_address: string`

        - `user_agent: string`

      - `UserActor object`

        - `type: optional "user_actor"`

          default: user_actor

        - `email_address: string`

          format: email

        - `ip_address: string`

        - `user_agent: string`

        - `user_id: string`

      - `UnauthenticatedUserActor object`

        - `type: optional "unauthenticated_user_actor"`

          default: unauthenticated_user_actor

        - `ip_address: string`

        - `user_agent: string`

        - `unauthenticated_email_address: optional string or null`

          format: email

      - `AnthropicActor object`

        - `type: optional "anthropic_actor"`

          default: anthropic_actor

        - `email_address: optional string or null`

          format: email

      - `SystemActor object`

        Automated background processing performed by Anthropic systems, acting
        without a user or customer credential.

        - `type: optional "system_actor"`

          default: system_actor

        - `service: optional string or null`

          Name of the automated process that performed the action, when known.

      - `AgentActor object`

        An agent acting under its own identity rather than a user's.

        - `type: optional "agent_actor"`

          default: agent_actor

        - `agent_id: string`

          The agent's ID, such as "cagt_01HX...".

      - `AdminAPIKeyActor object`

        - `type: optional "admin_api_key_actor"`

          default: admin_api_key_actor

        - `admin_api_key_id: string`

        - `ip_address: string`

        - `user_agent: string`

      - `ServiceAccountActor object`

        - `type: optional "service_account_actor"`

          default: service_account_actor

        - `ip_address: string`

        - `service_account_id: string`

        - `user_agent: string`

      - `ScimDirectorySyncActor object`

        - `type: optional "scim_directory_sync_actor"`

          default: scim_directory_sync_actor

        - `directory_id: string`

        - `workos_event_id: string`

        - `idp_connection_type: optional string or null`

      - `FederatedIdentityActor object`

        A federated external workload authenticated via a verified OIDC token.

        Carries the verified issuer, subject, and audience claims from the
        presented JWT.

        - `type: optional "federated_identity_actor"`

          default: federated_identity_actor

        - `issuer: string`

        - `subject: string`

        - `audience: optional array of string`

        - `ip_address: optional string or null`

        - `user_agent: optional string or null`

      - `FederatedActor object`

        An external identity asserted by a trusted provider — a cloud-provider
        gateway or a customer-registered federation issuer — acting without an
        Anthropic-provisioned account or service account.

        - `type: optional "federated_actor"`

          default: federated_actor

        - `provider: Aws or Azure or Gcp or Oidc`

          - `Aws object`

            Asserting party: the AWS account the organization is bound to.

            - `type: optional "aws"`

              default: aws

            - `account_id: string`

            - `signed_principal: string`

              The AWS-signed ARN of the IAM principal that requested the token.

          - `Azure object`

            Asserting party: the Azure subscription the organization is bound to.

            - `type: optional "azure"`

              default: azure

            - `subscription_id: string`

          - `Gcp object`

            Asserting party: the GCP project the organization is bound to.

            - `type: optional "gcp"`

              default: gcp

            - `project_number: string`

          - `Oidc object`

            Asserting party: a customer-registered OIDC federation issuer.

            - `type: optional "oidc"`

              default: oidc

            - `issuer: optional string or null`

              The federation issuer's URL. Null when the presented credential failed verification.

        - `ip_address: optional string or null`

        - `subject: optional string or null`

          The provider's verified identifier for the caller; its form depends on the provider.

        - `user_agent: optional string or null`

      - `AttestedDeviceActor object`

        An attested mobile device authenticated via Apple App Attest.

        - `type: optional "attested_device_actor"`

          default: attested_device_actor

        - `external_client_id: string`

        - `kid_hash: string`

        - `ip_address: optional string or null`

        - `user_agent: optional string or null`

    - `webhook_id: string`

      Tagged ID of the webhook

    - `id: optional string`

      Unique identifier for the activity e.g. 'activity_abcd1234'

    - `created_at: optional string`

      When this activity occurred.

      format: date-time

    - `organization_id: optional string or null`

      Organization ID this activity is associated with

    - `organization_uuid: optional string or null`

      Organization UUID where the activity occurred. Null when the activity is not tied to an organization (for example, login and logout events or calls to the Compliance API).

    - `scan_project_id: optional string or null`

      Tagged ID of the scan project (null for organization-wide webhooks)

  - `ClaudeCodeTeamMemoryACLUpdated object`

    An RBAC group was added to or removed from the Claude Code team-memory ACL.

    - `type: optional "claude_code_team_memory_acl_updated"`

      default: claude_code_team_memory_acl_updated

    - `action: "removed" or "set" or "unspecified"`

      Whether the group was set (added/updated) or removed

      - `"removed"`

      - `"set"`

      - `"unspecified"`

    - `actor: APIActor or UserActor or UnauthenticatedUserActor or 9 more`

      - `APIActor object`

        - `type: optional "api_actor"`

          default: api_actor

        - `api_key_id: string`

        - `ip_address: string`

        - `user_agent: string`

      - `UserActor object`

        - `type: optional "user_actor"`

          default: user_actor

        - `email_address: string`

          format: email

        - `ip_address: string`

        - `user_agent: string`

        - `user_id: string`

      - `UnauthenticatedUserActor object`

        - `type: optional "unauthenticated_user_actor"`

          default: unauthenticated_user_actor

        - `ip_address: string`

        - `user_agent: string`

        - `unauthenticated_email_address: optional string or null`

          format: email

      - `AnthropicActor object`

        - `type: optional "anthropic_actor"`

          default: anthropic_actor

        - `email_address: optional string or null`

          format: email

      - `SystemActor object`

        Automated background processing performed by Anthropic systems, acting
        without a user or customer credential.

        - `type: optional "system_actor"`

          default: system_actor

        - `service: optional string or null`

          Name of the automated process that performed the action, when known.

      - `AgentActor object`

        An agent acting under its own identity rather than a user's.

        - `type: optional "agent_actor"`

          default: agent_actor

        - `agent_id: string`

          The agent's ID, such as "cagt_01HX...".

      - `AdminAPIKeyActor object`

        - `type: optional "admin_api_key_actor"`

          default: admin_api_key_actor

        - `admin_api_key_id: string`

        - `ip_address: string`

        - `user_agent: string`

      - `ServiceAccountActor object`

        - `type: optional "service_account_actor"`

          default: service_account_actor

        - `ip_address: string`

        - `service_account_id: string`

        - `user_agent: string`

      - `ScimDirectorySyncActor object`

        - `type: optional "scim_directory_sync_actor"`

          default: scim_directory_sync_actor

        - `directory_id: string`

        - `workos_event_id: string`

        - `idp_connection_type: optional string or null`

      - `FederatedIdentityActor object`

        A federated external workload authenticated via a verified OIDC token.

        Carries the verified issuer, subject, and audience claims from the
        presented JWT.

        - `type: optional "federated_identity_actor"`

          default: federated_identity_actor

        - `issuer: string`

        - `subject: string`

        - `audience: optional array of string`

        - `ip_address: optional string or null`

        - `user_agent: optional string or null`

      - `FederatedActor object`

        An external identity asserted by a trusted provider — a cloud-provider
        gateway or a customer-registered federation issuer — acting without an
        Anthropic-provisioned account or service account.

        - `type: optional "federated_actor"`

          default: federated_actor

        - `provider: Aws or Azure or Gcp or Oidc`

          - `Aws object`

            Asserting party: the AWS account the organization is bound to.

            - `type: optional "aws"`

              default: aws

            - `account_id: string`

            - `signed_principal: string`

              The AWS-signed ARN of the IAM principal that requested the token.

          - `Azure object`

            Asserting party: the Azure subscription the organization is bound to.

            - `type: optional "azure"`

              default: azure

            - `subscription_id: string`

          - `Gcp object`

            Asserting party: the GCP project the organization is bound to.

            - `type: optional "gcp"`

              default: gcp

            - `project_number: string`

          - `Oidc object`

            Asserting party: a customer-registered OIDC federation issuer.

            - `type: optional "oidc"`

              default: oidc

            - `issuer: optional string or null`

              The federation issuer's URL. Null when the presented credential failed verification.

        - `ip_address: optional string or null`

        - `subject: optional string or null`

          The provider's verified identifier for the caller; its form depends on the provider.

        - `user_agent: optional string or null`

      - `AttestedDeviceActor object`

        An attested mobile device authenticated via Apple App Attest.

        - `type: optional "attested_device_actor"`

          default: attested_device_actor

        - `external_client_id: string`

        - `kid_hash: string`

        - `ip_address: optional string or null`

        - `user_agent: optional string or null`

    - `group_id: string`

      Tagged ID of the RBAC group

    - `id: optional string`

      Unique identifier for the activity e.g. 'activity_abcd1234'

    - `access_level: optional string or null`

      Access level granted (when action=set)

    - `created_at: optional string`

      When this activity occurred.

      format: date-time

    - `organization_id: optional string or null`

      Organization ID this activity is associated with

    - `organization_uuid: optional string or null`

      Organization UUID where the activity occurred. Null when the activity is not tied to an organization (for example, login and logout events or calls to the Compliance API).

    - `previous_access_level: optional string or null`

      Access level the group had before this change; absent when the group was not previously in the access list. For removals this is the access level that was removed.

  - `ClaudeCodeTeamMemoryUpdated object`

    Claude Code team memory shared with the organization was updated.

    - `type: optional "claude_code_team_memory_updated"`

      default: claude_code_team_memory_updated

    - `actor: APIActor or UserActor or UnauthenticatedUserActor or 9 more`

      - `APIActor object`

        - `type: optional "api_actor"`

          default: api_actor

        - `api_key_id: string`

        - `ip_address: string`

        - `user_agent: string`

      - `UserActor object`

        - `type: optional "user_actor"`

          default: user_actor

        - `email_address: string`

          format: email

        - `ip_address: string`

        - `user_agent: string`

        - `user_id: string`

      - `UnauthenticatedUserActor object`

        - `type: optional "unauthenticated_user_actor"`

          default: unauthenticated_user_actor

        - `ip_address: string`

        - `user_agent: string`

        - `unauthenticated_email_address: optional string or null`

          format: email

      - `AnthropicActor object`

        - `type: optional "anthropic_actor"`

          default: anthropic_actor

        - `email_address: optional string or null`

          format: email

      - `SystemActor object`

        Automated background processing performed by Anthropic systems, acting
        without a user or customer credential.

        - `type: optional "system_actor"`

          default: system_actor

        - `service: optional string or null`

          Name of the automated process that performed the action, when known.

      - `AgentActor object`

        An agent acting under its own identity rather than a user's.

        - `type: optional "agent_actor"`

          default: agent_actor

        - `agent_id: string`

          The agent's ID, such as "cagt_01HX...".

      - `AdminAPIKeyActor object`

        - `type: optional "admin_api_key_actor"`

          default: admin_api_key_actor

        - `admin_api_key_id: string`

        - `ip_address: string`

        - `user_agent: string`

      - `ServiceAccountActor object`

        - `type: optional "service_account_actor"`

          default: service_account_actor

        - `ip_address: string`

        - `service_account_id: string`

        - `user_agent: string`

      - `ScimDirectorySyncActor object`

        - `type: optional "scim_directory_sync_actor"`

          default: scim_directory_sync_actor

        - `directory_id: string`

        - `workos_event_id: string`

        - `idp_connection_type: optional string or null`

      - `FederatedIdentityActor object`

        A federated external workload authenticated via a verified OIDC token.

        Carries the verified issuer, subject, and audience claims from the
        presented JWT.

        - `type: optional "federated_identity_actor"`

          default: federated_identity_actor

        - `issuer: string`

        - `subject: string`

        - `audience: optional array of string`

        - `ip_address: optional string or null`

        - `user_agent: optional string or null`

      - `FederatedActor object`

        An external identity asserted by a trusted provider — a cloud-provider
        gateway or a customer-registered federation issuer — acting without an
        Anthropic-provisioned account or service account.

        - `type: optional "federated_actor"`

          default: federated_actor

        - `provider: Aws or Azure or Gcp or Oidc`

          - `Aws object`

            Asserting party: the AWS account the organization is bound to.

            - `type: optional "aws"`

              default: aws

            - `account_id: string`

            - `signed_principal: string`

              The AWS-signed ARN of the IAM principal that requested the token.

          - `Azure object`

            Asserting party: the Azure subscription the organization is bound to.

            - `type: optional "azure"`

              default: azure

            - `subscription_id: string`

          - `Gcp object`

            Asserting party: the GCP project the organization is bound to.

            - `type: optional "gcp"`

              default: gcp

            - `project_number: string`

          - `Oidc object`

            Asserting party: a customer-registered OIDC federation issuer.

            - `type: optional "oidc"`

              default: oidc

            - `issuer: optional string or null`

              The federation issuer's URL. Null when the presented credential failed verification.

        - `ip_address: optional string or null`

        - `subject: optional string or null`

          The provider's verified identifier for the caller; its form depends on the provider.

        - `user_agent: optional string or null`

      - `AttestedDeviceActor object`

        An attested mobile device authenticated via Apple App Attest.

        - `type: optional "attested_device_actor"`

          default: attested_device_actor

        - `external_client_id: string`

        - `kid_hash: string`

        - `ip_address: optional string or null`

        - `user_agent: optional string or null`

    - `deleted_all: boolean`

      True when the entire team memory store for this scope was deleted in one request.

    - `id: optional string`

      Unique identifier for the activity e.g. 'activity_abcd1234'

    - `created_at: optional string`

      When this activity occurred.

      format: date-time

    - `keys_deleted: optional array of string`

      Withdrawn — never populated. See `keys_deleted_count`.

    - `keys_deleted_count: optional number or null`

      Number of team memory entries removed.

    - `keys_written: optional array of string`

      Withdrawn — never populated. See `keys_written_count`.

    - `keys_written_count: optional number or null`

      Number of team memory entries created or updated.

    - `new_checksum: optional string or null`

      Checksum of the team memory after this change.

    - `organization_id: optional string or null`

      Organization ID this activity is associated with

    - `organization_uuid: optional string or null`

      Organization UUID where the activity occurred. Null when the activity is not tied to an organization (for example, login and logout events or calls to the Compliance API).

    - `previous_checksum: optional string or null`

      Checksum of the team memory before this change; null when it did not exist.

    - `repo: optional string or null`

      Withdrawn — never populated.

    - `version: optional number or null`

      Version number of the team memory store after this change.

  - `ClaudeCodeTeamOnboardingGuideUpdated object`

    A Claude Code team onboarding guide was created, updated, or deleted.

    - `type: optional "claude_code_team_onboarding_guide_updated"`

      default: claude_code_team_onboarding_guide_updated

    - `action: "created" or "deleted" or "unspecified" or "updated"`

      The state change applied to the onboarding guide.

      - `"created"`

      - `"deleted"`

      - `"unspecified"`

      - `"updated"`

    - `actor: APIActor or UserActor or UnauthenticatedUserActor or 9 more`

      - `APIActor object`

        - `type: optional "api_actor"`

          default: api_actor

        - `api_key_id: string`

        - `ip_address: string`

        - `user_agent: string`

      - `UserActor object`

        - `type: optional "user_actor"`

          default: user_actor

        - `email_address: string`

          format: email

        - `ip_address: string`

        - `user_agent: string`

        - `user_id: string`

      - `UnauthenticatedUserActor object`

        - `type: optional "unauthenticated_user_actor"`

          default: unauthenticated_user_actor

        - `ip_address: string`

        - `user_agent: string`

        - `unauthenticated_email_address: optional string or null`

          format: email

      - `AnthropicActor object`

        - `type: optional "anthropic_actor"`

          default: anthropic_actor

        - `email_address: optional string or null`

          format: email

      - `SystemActor object`

        Automated background processing performed by Anthropic systems, acting
        without a user or customer credential.

        - `type: optional "system_actor"`

          default: system_actor

        - `service: optional string or null`

          Name of the automated process that performed the action, when known.

      - `AgentActor object`

        An agent acting under its own identity rather than a user's.

        - `type: optional "agent_actor"`

          default: agent_actor

        - `agent_id: string`

          The agent's ID, such as "cagt_01HX...".

      - `AdminAPIKeyActor object`

        - `type: optional "admin_api_key_actor"`

          default: admin_api_key_actor

        - `admin_api_key_id: string`

        - `ip_address: string`

        - `user_agent: string`

      - `ServiceAccountActor object`

        - `type: optional "service_account_actor"`

          default: service_account_actor

        - `ip_address: string`

        - `service_account_id: string`

        - `user_agent: string`

      - `ScimDirectorySyncActor object`

        - `type: optional "scim_directory_sync_actor"`

          default: scim_directory_sync_actor

        - `directory_id: string`

        - `workos_event_id: string`

        - `idp_connection_type: optional string or null`

      - `FederatedIdentityActor object`

        A federated external workload authenticated via a verified OIDC token.

        Carries the verified issuer, subject, and audience claims from the
        presented JWT.

        - `type: optional "federated_identity_actor"`

          default: federated_identity_actor

        - `issuer: string`

        - `subject: string`

        - `audience: optional array of string`

        - `ip_address: optional string or null`

        - `user_agent: optional string or null`

      - `FederatedActor object`

        An external identity asserted by a trusted provider — a cloud-provider
        gateway or a customer-registered federation issuer — acting without an
        Anthropic-provisioned account or service account.

        - `type: optional "federated_actor"`

          default: federated_actor

        - `provider: Aws or Azure or Gcp or Oidc`

          - `Aws object`

            Asserting party: the AWS account the organization is bound to.

            - `type: optional "aws"`

              default: aws

            - `account_id: string`

            - `signed_principal: string`

              The AWS-signed ARN of the IAM principal that requested the token.

          - `Azure object`

            Asserting party: the Azure subscription the organization is bound to.

            - `type: optional "azure"`

              default: azure

            - `subscription_id: string`

          - `Gcp object`

            Asserting party: the GCP project the organization is bound to.

            - `type: optional "gcp"`

              default: gcp

            - `project_number: string`

          - `Oidc object`

            Asserting party: a customer-registered OIDC federation issuer.

            - `type: optional "oidc"`

              default: oidc

            - `issuer: optional string or null`

              The federation issuer's URL. Null when the presented credential failed verification.

        - `ip_address: optional string or null`

        - `subject: optional string or null`

          The provider's verified identifier for the caller; its form depends on the provider.

        - `user_agent: optional string or null`

      - `AttestedDeviceActor object`

        An attested mobile device authenticated via Apple App Attest.

        - `type: optional "attested_device_actor"`

          default: attested_device_actor

        - `external_client_id: string`

        - `kid_hash: string`

        - `ip_address: optional string or null`

        - `user_agent: optional string or null`

    - `guide_short_code: string`

      Short code identifying the onboarding guide — the public URL handle shown in the share link.

    - `id: optional string`

      Unique identifier for the activity e.g. 'activity_abcd1234'

    - `created_at: optional string`

      When this activity occurred.

      format: date-time

    - `guide_id: optional string or null`

      Tagged ID of the onboarding guide.

    - `guide_name: optional string or null`

      Withdrawn — never populated.

    - `new_checksum: optional string or null`

      Checksum of the guide content after this change; null when the guide was deleted.

    - `organization_id: optional string or null`

      Organization ID this activity is associated with

    - `organization_uuid: optional string or null`

      Organization UUID where the activity occurred. Null when the activity is not tied to an organization (for example, login and logout events or calls to the Compliance API).

    - `previous_checksum: optional string or null`

      Checksum of the guide content before this change; null when the guide did not exist.

  - `ClaudeCodeUsageDataDeleted object`

    All of the organization's Claude Code usage data was deleted from its usage analytics.

    - `type: optional "claude_code_usage_data_deleted"`

      default: claude_code_usage_data_deleted

    - `actor: APIActor or UserActor or UnauthenticatedUserActor or 9 more`

      - `APIActor object`

        - `type: optional "api_actor"`

          default: api_actor

        - `api_key_id: string`

        - `ip_address: string`

        - `user_agent: string`

      - `UserActor object`

        - `type: optional "user_actor"`

          default: user_actor

        - `email_address: string`

          format: email

        - `ip_address: string`

        - `user_agent: string`

        - `user_id: string`

      - `UnauthenticatedUserActor object`

        - `type: optional "unauthenticated_user_actor"`

          default: unauthenticated_user_actor

        - `ip_address: string`

        - `user_agent: string`

        - `unauthenticated_email_address: optional string or null`

          format: email

      - `AnthropicActor object`

        - `type: optional "anthropic_actor"`

          default: anthropic_actor

        - `email_address: optional string or null`

          format: email

      - `SystemActor object`

        Automated background processing performed by Anthropic systems, acting
        without a user or customer credential.

        - `type: optional "system_actor"`

          default: system_actor

        - `service: optional string or null`

          Name of the automated process that performed the action, when known.

      - `AgentActor object`

        An agent acting under its own identity rather than a user's.

        - `type: optional "agent_actor"`

          default: agent_actor

        - `agent_id: string`

          The agent's ID, such as "cagt_01HX...".

      - `AdminAPIKeyActor object`

        - `type: optional "admin_api_key_actor"`

          default: admin_api_key_actor

        - `admin_api_key_id: string`

        - `ip_address: string`

        - `user_agent: string`

      - `ServiceAccountActor object`

        - `type: optional "service_account_actor"`

          default: service_account_actor

        - `ip_address: string`

        - `service_account_id: string`

        - `user_agent: string`

      - `ScimDirectorySyncActor object`

        - `type: optional "scim_directory_sync_actor"`

          default: scim_directory_sync_actor

        - `directory_id: string`

        - `workos_event_id: string`

        - `idp_connection_type: optional string or null`

      - `FederatedIdentityActor object`

        A federated external workload authenticated via a verified OIDC token.

        Carries the verified issuer, subject, and audience claims from the
        presented JWT.

        - `type: optional "federated_identity_actor"`

          default: federated_identity_actor

        - `issuer: string`

        - `subject: string`

        - `audience: optional array of string`

        - `ip_address: optional string or null`

        - `user_agent: optional string or null`

      - `FederatedActor object`

        An external identity asserted by a trusted provider — a cloud-provider
        gateway or a customer-registered federation issuer — acting without an
        Anthropic-provisioned account or service account.

        - `type: optional "federated_actor"`

          default: federated_actor

        - `provider: Aws or Azure or Gcp or Oidc`

          - `Aws object`

            Asserting party: the AWS account the organization is bound to.

            - `type: optional "aws"`

              default: aws

            - `account_id: string`

            - `signed_principal: string`

              The AWS-signed ARN of the IAM principal that requested the token.

          - `Azure object`

            Asserting party: the Azure subscription the organization is bound to.

            - `type: optional "azure"`

              default: azure

            - `subscription_id: string`

          - `Gcp object`

            Asserting party: the GCP project the organization is bound to.

            - `type: optional "gcp"`

              default: gcp

            - `project_number: string`

          - `Oidc object`

            Asserting party: a customer-registered OIDC federation issuer.

            - `type: optional "oidc"`

              default: oidc

            - `issuer: optional string or null`

              The federation issuer's URL. Null when the presented credential failed verification.

        - `ip_address: optional string or null`

        - `subject: optional string or null`

          The provider's verified identifier for the caller; its form depends on the provider.

        - `user_agent: optional string or null`

      - `AttestedDeviceActor object`

        An attested mobile device authenticated via Apple App Attest.

        - `type: optional "attested_device_actor"`

          default: attested_device_actor

        - `external_client_id: string`

        - `kid_hash: string`

        - `ip_address: optional string or null`

        - `user_agent: optional string or null`

    - `id: optional string`

      Unique identifier for the activity e.g. 'activity_abcd1234'

    - `created_at: optional string`

      When this activity occurred.

      format: date-time

    - `organization_id: optional string or null`

      Organization ID this activity is associated with

    - `organization_uuid: optional string or null`

      Organization UUID where the activity occurred. Null when the activity is not tied to an organization (for example, login and logout events or calls to the Compliance API).

  - `ClaudeCodeUserMarketplacesUpdated object`

    A user's Claude Code plugin marketplace selections were updated on Anthropic servers.

    - `type: optional "claude_code_user_marketplaces_updated"`

      default: claude_code_user_marketplaces_updated

    - `actor: APIActor or UserActor or UnauthenticatedUserActor or 9 more`

      - `APIActor object`

        - `type: optional "api_actor"`

          default: api_actor

        - `api_key_id: string`

        - `ip_address: string`

        - `user_agent: string`

      - `UserActor object`

        - `type: optional "user_actor"`

          default: user_actor

        - `email_address: string`

          format: email

        - `ip_address: string`

        - `user_agent: string`

        - `user_id: string`

      - `UnauthenticatedUserActor object`

        - `type: optional "unauthenticated_user_actor"`

          default: unauthenticated_user_actor

        - `ip_address: string`

        - `user_agent: string`

        - `unauthenticated_email_address: optional string or null`

          format: email

      - `AnthropicActor object`

        - `type: optional "anthropic_actor"`

          default: anthropic_actor

        - `email_address: optional string or null`

          format: email

      - `SystemActor object`

        Automated background processing performed by Anthropic systems, acting
        without a user or customer credential.

        - `type: optional "system_actor"`

          default: system_actor

        - `service: optional string or null`

          Name of the automated process that performed the action, when known.

      - `AgentActor object`

        An agent acting under its own identity rather than a user's.

        - `type: optional "agent_actor"`

          default: agent_actor

        - `agent_id: string`

          The agent's ID, such as "cagt_01HX...".

      - `AdminAPIKeyActor object`

        - `type: optional "admin_api_key_actor"`

          default: admin_api_key_actor

        - `admin_api_key_id: string`

        - `ip_address: string`

        - `user_agent: string`

      - `ServiceAccountActor object`

        - `type: optional "service_account_actor"`

          default: service_account_actor

        - `ip_address: string`

        - `service_account_id: string`

        - `user_agent: string`

      - `ScimDirectorySyncActor object`

        - `type: optional "scim_directory_sync_actor"`

          default: scim_directory_sync_actor

        - `directory_id: string`

        - `workos_event_id: string`

        - `idp_connection_type: optional string or null`

      - `FederatedIdentityActor object`

        A federated external workload authenticated via a verified OIDC token.

        Carries the verified issuer, subject, and audience claims from the
        presented JWT.

        - `type: optional "federated_identity_actor"`

          default: federated_identity_actor

        - `issuer: string`

        - `subject: string`

        - `audience: optional array of string`

        - `ip_address: optional string or null`

        - `user_agent: optional string or null`

      - `FederatedActor object`

        An external identity asserted by a trusted provider — a cloud-provider
        gateway or a customer-registered federation issuer — acting without an
        Anthropic-provisioned account or service account.

        - `type: optional "federated_actor"`

          default: federated_actor

        - `provider: Aws or Azure or Gcp or Oidc`

          - `Aws object`

            Asserting party: the AWS account the organization is bound to.

            - `type: optional "aws"`

              default: aws

            - `account_id: string`

            - `signed_principal: string`

              The AWS-signed ARN of the IAM principal that requested the token.

          - `Azure object`

            Asserting party: the Azure subscription the organization is bound to.

            - `type: optional "azure"`

              default: azure

            - `subscription_id: string`

          - `Gcp object`

            Asserting party: the GCP project the organization is bound to.

            - `type: optional "gcp"`

              default: gcp

            - `project_number: string`

          - `Oidc object`

            Asserting party: a customer-registered OIDC federation issuer.

            - `type: optional "oidc"`

              default: oidc

            - `issuer: optional string or null`

              The federation issuer's URL. Null when the presented credential failed verification.

        - `ip_address: optional string or null`

        - `subject: optional string or null`

          The provider's verified identifier for the caller; its form depends on the provider.

        - `user_agent: optional string or null`

      - `AttestedDeviceActor object`

        An attested mobile device authenticated via Apple App Attest.

        - `type: optional "attested_device_actor"`

          default: attested_device_actor

        - `external_client_id: string`

        - `kid_hash: string`

        - `ip_address: optional string or null`

        - `user_agent: optional string or null`

    - `deleted_all: boolean`

      True when all of the user's marketplace selections were removed in one request.

    - `id: optional string`

      Unique identifier for the activity e.g. 'activity_abcd1234'

    - `created_at: optional string`

      When this activity occurred.

      format: date-time

    - `keys_deleted: optional array of string`

      Withdrawn — never populated. See `keys_deleted_count`.

    - `keys_deleted_count: optional number or null`

      Number of marketplace selections removed.

    - `keys_written: optional array of string`

      Withdrawn — never populated. See `keys_written_count`.

    - `keys_written_count: optional number or null`

      Number of marketplace selections added or whose source changed.

    - `new_value: optional string or null`

      Withdrawn — never populated.

    - `organization_id: optional string or null`

      Organization ID this activity is associated with

    - `organization_uuid: optional string or null`

      Organization UUID where the activity occurred. Null when the activity is not tied to an organization (for example, login and logout events or calls to the Compliance API).

    - `previous_value: optional string or null`

      Withdrawn — never populated.

  - `ClaudeCodeUserMemoryUpdated object`

    A user's synced private Claude Code memory was updated or deleted on Anthropic servers.

    - `type: optional "claude_code_user_memory_updated"`

      default: claude_code_user_memory_updated

    - `actor: APIActor or UserActor or UnauthenticatedUserActor or 9 more`

      - `APIActor object`

        - `type: optional "api_actor"`

          default: api_actor

        - `api_key_id: string`

        - `ip_address: string`

        - `user_agent: string`

      - `UserActor object`

        - `type: optional "user_actor"`

          default: user_actor

        - `email_address: string`

          format: email

        - `ip_address: string`

        - `user_agent: string`

        - `user_id: string`

      - `UnauthenticatedUserActor object`

        - `type: optional "unauthenticated_user_actor"`

          default: unauthenticated_user_actor

        - `ip_address: string`

        - `user_agent: string`

        - `unauthenticated_email_address: optional string or null`

          format: email

      - `AnthropicActor object`

        - `type: optional "anthropic_actor"`

          default: anthropic_actor

        - `email_address: optional string or null`

          format: email

      - `SystemActor object`

        Automated background processing performed by Anthropic systems, acting
        without a user or customer credential.

        - `type: optional "system_actor"`

          default: system_actor

        - `service: optional string or null`

          Name of the automated process that performed the action, when known.

      - `AgentActor object`

        An agent acting under its own identity rather than a user's.

        - `type: optional "agent_actor"`

          default: agent_actor

        - `agent_id: string`

          The agent's ID, such as "cagt_01HX...".

      - `AdminAPIKeyActor object`

        - `type: optional "admin_api_key_actor"`

          default: admin_api_key_actor

        - `admin_api_key_id: string`

        - `ip_address: string`

        - `user_agent: string`

      - `ServiceAccountActor object`

        - `type: optional "service_account_actor"`

          default: service_account_actor

        - `ip_address: string`

        - `service_account_id: string`

        - `user_agent: string`

      - `ScimDirectorySyncActor object`

        - `type: optional "scim_directory_sync_actor"`

          default: scim_directory_sync_actor

        - `directory_id: string`

        - `workos_event_id: string`

        - `idp_connection_type: optional string or null`

      - `FederatedIdentityActor object`

        A federated external workload authenticated via a verified OIDC token.

        Carries the verified issuer, subject, and audience claims from the
        presented JWT.

        - `type: optional "federated_identity_actor"`

          default: federated_identity_actor

        - `issuer: string`

        - `subject: string`

        - `audience: optional array of string`

        - `ip_address: optional string or null`

        - `user_agent: optional string or null`

      - `FederatedActor object`

        An external identity asserted by a trusted provider — a cloud-provider
        gateway or a customer-registered federation issuer — acting without an
        Anthropic-provisioned account or service account.

        - `type: optional "federated_actor"`

          default: federated_actor

        - `provider: Aws or Azure or Gcp or Oidc`

          - `Aws object`

            Asserting party: the AWS account the organization is bound to.

            - `type: optional "aws"`

              default: aws

            - `account_id: string`

            - `signed_principal: string`

              The AWS-signed ARN of the IAM principal that requested the token.

          - `Azure object`

            Asserting party: the Azure subscription the organization is bound to.

            - `type: optional "azure"`

              default: azure

            - `subscription_id: string`

          - `Gcp object`

            Asserting party: the GCP project the organization is bound to.

            - `type: optional "gcp"`

              default: gcp

            - `project_number: string`

          - `Oidc object`

            Asserting party: a customer-registered OIDC federation issuer.

            - `type: optional "oidc"`

              default: oidc

            - `issuer: optional string or null`

              The federation issuer's URL. Null when the presented credential failed verification.

        - `ip_address: optional string or null`

        - `subject: optional string or null`

          The provider's verified identifier for the caller; its form depends on the provider.

        - `user_agent: optional string or null`

      - `AttestedDeviceActor object`

        An attested mobile device authenticated via Apple App Attest.

        - `type: optional "attested_device_actor"`

          default: attested_device_actor

        - `external_client_id: string`

        - `kid_hash: string`

        - `ip_address: optional string or null`

        - `user_agent: optional string or null`

    - `deleted_all: boolean`

      True when the user's entire synced memory for this scope was deleted in one request.

    - `id: optional string`

      Unique identifier for the activity e.g. 'activity_abcd1234'

    - `created_at: optional string`

      When this activity occurred.

      format: date-time

    - `keys_deleted: optional array of string`

      Withdrawn — never populated. See `keys_deleted_count`.

    - `keys_deleted_count: optional number or null`

      Number of memory file paths removed.

    - `keys_written: optional array of string`

      Withdrawn — never populated. See `keys_written_count`.

    - `keys_written_count: optional number or null`

      Number of memory file paths created or updated.

    - `new_checksum: optional string or null`

      Checksum of the user's synced memory after this change.

    - `organization_id: optional string or null`

      Organization ID this activity is associated with

    - `organization_uuid: optional string or null`

      Organization UUID where the activity occurred. Null when the activity is not tied to an organization (for example, login and logout events or calls to the Compliance API).

    - `previous_checksum: optional string or null`

      Checksum of the user's synced memory before this change; null when the store did not exist.

    - `repo: optional string or null`

      Withdrawn — never populated.

  - `ClaudeCodeUserPluginsUpdated object`

    A user's Claude Code plugin selections — which plugins are installed and enabled — were updated on Anthropic servers.

    - `type: optional "claude_code_user_plugins_updated"`

      default: claude_code_user_plugins_updated

    - `actor: APIActor or UserActor or UnauthenticatedUserActor or 9 more`

      - `APIActor object`

        - `type: optional "api_actor"`

          default: api_actor

        - `api_key_id: string`

        - `ip_address: string`

        - `user_agent: string`

      - `UserActor object`

        - `type: optional "user_actor"`

          default: user_actor

        - `email_address: string`

          format: email

        - `ip_address: string`

        - `user_agent: string`

        - `user_id: string`

      - `UnauthenticatedUserActor object`

        - `type: optional "unauthenticated_user_actor"`

          default: unauthenticated_user_actor

        - `ip_address: string`

        - `user_agent: string`

        - `unauthenticated_email_address: optional string or null`

          format: email

      - `AnthropicActor object`

        - `type: optional "anthropic_actor"`

          default: anthropic_actor

        - `email_address: optional string or null`

          format: email

      - `SystemActor object`

        Automated background processing performed by Anthropic systems, acting
        without a user or customer credential.

        - `type: optional "system_actor"`

          default: system_actor

        - `service: optional string or null`

          Name of the automated process that performed the action, when known.

      - `AgentActor object`

        An agent acting under its own identity rather than a user's.

        - `type: optional "agent_actor"`

          default: agent_actor

        - `agent_id: string`

          The agent's ID, such as "cagt_01HX...".

      - `AdminAPIKeyActor object`

        - `type: optional "admin_api_key_actor"`

          default: admin_api_key_actor

        - `admin_api_key_id: string`

        - `ip_address: string`

        - `user_agent: string`

      - `ServiceAccountActor object`

        - `type: optional "service_account_actor"`

          default: service_account_actor

        - `ip_address: string`

        - `service_account_id: string`

        - `user_agent: string`

      - `ScimDirectorySyncActor object`

        - `type: optional "scim_directory_sync_actor"`

          default: scim_directory_sync_actor

        - `directory_id: string`

        - `workos_event_id: string`

        - `idp_connection_type: optional string or null`

      - `FederatedIdentityActor object`

        A federated external workload authenticated via a verified OIDC token.

        Carries the verified issuer, subject, and audience claims from the
        presented JWT.

        - `type: optional "federated_identity_actor"`

          default: federated_identity_actor

        - `issuer: string`

        - `subject: string`

        - `audience: optional array of string`

        - `ip_address: optional string or null`

        - `user_agent: optional string or null`

      - `FederatedActor object`

        An external identity asserted by a trusted provider — a cloud-provider
        gateway or a customer-registered federation issuer — acting without an
        Anthropic-provisioned account or service account.

        - `type: optional "federated_actor"`

          default: federated_actor

        - `provider: Aws or Azure or Gcp or Oidc`

          - `Aws object`

            Asserting party: the AWS account the organization is bound to.

            - `type: optional "aws"`

              default: aws

            - `account_id: string`

            - `signed_principal: string`

              The AWS-signed ARN of the IAM principal that requested the token.

          - `Azure object`

            Asserting party: the Azure subscription the organization is bound to.

            - `type: optional "azure"`

              default: azure

            - `subscription_id: string`

          - `Gcp object`

            Asserting party: the GCP project the organization is bound to.

            - `type: optional "gcp"`

              default: gcp

            - `project_number: string`

          - `Oidc object`

            Asserting party: a customer-registered OIDC federation issuer.

            - `type: optional "oidc"`

              default: oidc

            - `issuer: optional string or null`

              The federation issuer's URL. Null when the presented credential failed verification.

        - `ip_address: optional string or null`

        - `subject: optional string or null`

          The provider's verified identifier for the caller; its form depends on the provider.

        - `user_agent: optional string or null`

      - `AttestedDeviceActor object`

        An attested mobile device authenticated via Apple App Attest.

        - `type: optional "attested_device_actor"`

          default: attested_device_actor

        - `external_client_id: string`

        - `kid_hash: string`

        - `ip_address: optional string or null`

        - `user_agent: optional string or null`

    - `deleted_all: boolean`

      True when all of the user's plugin selections were removed in one request.

    - `id: optional string`

      Unique identifier for the activity e.g. 'activity_abcd1234'

    - `created_at: optional string`

      When this activity occurred.

      format: date-time

    - `keys_deleted: optional array of string`

      Withdrawn — never populated. See `keys_deleted_count`.

    - `keys_deleted_count: optional number or null`

      Number of plugin selections removed.

    - `keys_written: optional array of string`

      Withdrawn — never populated. See `keys_written_count`.

    - `keys_written_count: optional number or null`

      Number of plugin selections added or whose enabled state changed.

    - `new_value: optional string or null`

      The targeted plugin's new enabled state, when a single plugin's state changed.

    - `organization_id: optional string or null`

      Organization ID this activity is associated with

    - `organization_uuid: optional string or null`

      Organization UUID where the activity occurred. Null when the activity is not tied to an organization (for example, login and logout events or calls to the Compliance API).

    - `previous_value: optional string or null`

      The targeted plugin's previous enabled state, when a single plugin's state changed; null when the plugin did not previously exist or multiple plugins changed.

  - `ClaudeCodeUserSettingsUpdated object`

    A user's synced Claude Code settings were updated or deleted on Anthropic servers.

    - `type: optional "claude_code_user_settings_updated"`

      default: claude_code_user_settings_updated

    - `actor: APIActor or UserActor or UnauthenticatedUserActor or 9 more`

      - `APIActor object`

        - `type: optional "api_actor"`

          default: api_actor

        - `api_key_id: string`

        - `ip_address: string`

        - `user_agent: string`

      - `UserActor object`

        - `type: optional "user_actor"`

          default: user_actor

        - `email_address: string`

          format: email

        - `ip_address: string`

        - `user_agent: string`

        - `user_id: string`

      - `UnauthenticatedUserActor object`

        - `type: optional "unauthenticated_user_actor"`

          default: unauthenticated_user_actor

        - `ip_address: string`

        - `user_agent: string`

        - `unauthenticated_email_address: optional string or null`

          format: email

      - `AnthropicActor object`

        - `type: optional "anthropic_actor"`

          default: anthropic_actor

        - `email_address: optional string or null`

          format: email

      - `SystemActor object`

        Automated background processing performed by Anthropic systems, acting
        without a user or customer credential.

        - `type: optional "system_actor"`

          default: system_actor

        - `service: optional string or null`

          Name of the automated process that performed the action, when known.

      - `AgentActor object`

        An agent acting under its own identity rather than a user's.

        - `type: optional "agent_actor"`

          default: agent_actor

        - `agent_id: string`

          The agent's ID, such as "cagt_01HX...".

      - `AdminAPIKeyActor object`

        - `type: optional "admin_api_key_actor"`

          default: admin_api_key_actor

        - `admin_api_key_id: string`

        - `ip_address: string`

        - `user_agent: string`

      - `ServiceAccountActor object`

        - `type: optional "service_account_actor"`

          default: service_account_actor

        - `ip_address: string`

        - `service_account_id: string`

        - `user_agent: string`

      - `ScimDirectorySyncActor object`

        - `type: optional "scim_directory_sync_actor"`

          default: scim_directory_sync_actor

        - `directory_id: string`

        - `workos_event_id: string`

        - `idp_connection_type: optional string or null`

      - `FederatedIdentityActor object`

        A federated external workload authenticated via a verified OIDC token.

        Carries the verified issuer, subject, and audience claims from the
        presented JWT.

        - `type: optional "federated_identity_actor"`

          default: federated_identity_actor

        - `issuer: string`

        - `subject: string`

        - `audience: optional array of string`

        - `ip_address: optional string or null`

        - `user_agent: optional string or null`

      - `FederatedActor object`

        An external identity asserted by a trusted provider — a cloud-provider
        gateway or a customer-registered federation issuer — acting without an
        Anthropic-provisioned account or service account.

        - `type: optional "federated_actor"`

          default: federated_actor

        - `provider: Aws or Azure or Gcp or Oidc`

          - `Aws object`

            Asserting party: the AWS account the organization is bound to.

            - `type: optional "aws"`

              default: aws

            - `account_id: string`

            - `signed_principal: string`

              The AWS-signed ARN of the IAM principal that requested the token.

          - `Azure object`

            Asserting party: the Azure subscription the organization is bound to.

            - `type: optional "azure"`

              default: azure

            - `subscription_id: string`

          - `Gcp object`

            Asserting party: the GCP project the organization is bound to.

            - `type: optional "gcp"`

              default: gcp

            - `project_number: string`

          - `Oidc object`

            Asserting party: a customer-registered OIDC federation issuer.

            - `type: optional "oidc"`

              default: oidc

            - `issuer: optional string or null`

              The federation issuer's URL. Null when the presented credential failed verification.

        - `ip_address: optional string or null`

        - `subject: optional string or null`

          The provider's verified identifier for the caller; its form depends on the provider.

        - `user_agent: optional string or null`

      - `AttestedDeviceActor object`

        An attested mobile device authenticated via Apple App Attest.

        - `type: optional "attested_device_actor"`

          default: attested_device_actor

        - `external_client_id: string`

        - `kid_hash: string`

        - `ip_address: optional string or null`

        - `user_agent: optional string or null`

    - `deleted_all: boolean`

      True when the user's entire synced settings store was deleted in one request.

    - `id: optional string`

      Unique identifier for the activity e.g. 'activity_abcd1234'

    - `created_at: optional string`

      When this activity occurred.

      format: date-time

    - `keys_deleted: optional array of string`

      Withdrawn — never populated. See `keys_deleted_count`.

    - `keys_deleted_count: optional number or null`

      Number of settings entries removed.

    - `keys_written: optional array of string`

      Withdrawn — never populated. See `keys_written_count`.

    - `keys_written_count: optional number or null`

      Number of settings entries created or updated.

    - `new_checksum: optional string or null`

      Checksum of the user's synced settings after this change.

    - `organization_id: optional string or null`

      Organization ID this activity is associated with

    - `organization_uuid: optional string or null`

      Organization UUID where the activity occurred. Null when the activity is not tied to an organization (for example, login and logout events or calls to the Compliance API).

    - `previous_checksum: optional string or null`

      Checksum of the user's synced settings before this change; null when the store did not exist.

  - `ClaudeDesktopDeploymentConfigurationUpdated object`

    An administrator created or replaced the organization's Claude Desktop deployment configuration, which tells members' desktop apps which inference provider to use and which desktop policies apply; the event records the resulting provider, status and version, which endpoint settings changed and the host names they pointed at before and after, which settings that run or read something on members' machines changed, and which non-URL provider / project / account / client settings changed -- not the configuration content.

    - `type: optional "claude_desktop_deployment_configuration_updated"`

      default: claude_desktop_deployment_configuration_updated

    - `actor: APIActor or UserActor or UnauthenticatedUserActor or 9 more`

      - `APIActor object`

        - `type: optional "api_actor"`

          default: api_actor

        - `api_key_id: string`

        - `ip_address: string`

        - `user_agent: string`

      - `UserActor object`

        - `type: optional "user_actor"`

          default: user_actor

        - `email_address: string`

          format: email

        - `ip_address: string`

        - `user_agent: string`

        - `user_id: string`

      - `UnauthenticatedUserActor object`

        - `type: optional "unauthenticated_user_actor"`

          default: unauthenticated_user_actor

        - `ip_address: string`

        - `user_agent: string`

        - `unauthenticated_email_address: optional string or null`

          format: email

      - `AnthropicActor object`

        - `type: optional "anthropic_actor"`

          default: anthropic_actor

        - `email_address: optional string or null`

          format: email

      - `SystemActor object`

        Automated background processing performed by Anthropic systems, acting
        without a user or customer credential.

        - `type: optional "system_actor"`

          default: system_actor

        - `service: optional string or null`

          Name of the automated process that performed the action, when known.

      - `AgentActor object`

        An agent acting under its own identity rather than a user's.

        - `type: optional "agent_actor"`

          default: agent_actor

        - `agent_id: string`

          The agent's ID, such as "cagt_01HX...".

      - `AdminAPIKeyActor object`

        - `type: optional "admin_api_key_actor"`

          default: admin_api_key_actor

        - `admin_api_key_id: string`

        - `ip_address: string`

        - `user_agent: string`

      - `ServiceAccountActor object`

        - `type: optional "service_account_actor"`

          default: service_account_actor

        - `ip_address: string`

        - `service_account_id: string`

        - `user_agent: string`

      - `ScimDirectorySyncActor object`

        - `type: optional "scim_directory_sync_actor"`

          default: scim_directory_sync_actor

        - `directory_id: string`

        - `workos_event_id: string`

        - `idp_connection_type: optional string or null`

      - `FederatedIdentityActor object`

        A federated external workload authenticated via a verified OIDC token.

        Carries the verified issuer, subject, and audience claims from the
        presented JWT.

        - `type: optional "federated_identity_actor"`

          default: federated_identity_actor

        - `issuer: string`

        - `subject: string`

        - `audience: optional array of string`

        - `ip_address: optional string or null`

        - `user_agent: optional string or null`

      - `FederatedActor object`

        An external identity asserted by a trusted provider — a cloud-provider
        gateway or a customer-registered federation issuer — acting without an
        Anthropic-provisioned account or service account.

        - `type: optional "federated_actor"`

          default: federated_actor

        - `provider: Aws or Azure or Gcp or Oidc`

          - `Aws object`

            Asserting party: the AWS account the organization is bound to.

            - `type: optional "aws"`

              default: aws

            - `account_id: string`

            - `signed_principal: string`

              The AWS-signed ARN of the IAM principal that requested the token.

          - `Azure object`

            Asserting party: the Azure subscription the organization is bound to.

            - `type: optional "azure"`

              default: azure

            - `subscription_id: string`

          - `Gcp object`

            Asserting party: the GCP project the organization is bound to.

            - `type: optional "gcp"`

              default: gcp

            - `project_number: string`

          - `Oidc object`

            Asserting party: a customer-registered OIDC federation issuer.

            - `type: optional "oidc"`

              default: oidc

            - `issuer: optional string or null`

              The federation issuer's URL. Null when the presented credential failed verification.

        - `ip_address: optional string or null`

        - `subject: optional string or null`

          The provider's verified identifier for the caller; its form depends on the provider.

        - `user_agent: optional string or null`

      - `AttestedDeviceActor object`

        An attested mobile device authenticated via Apple App Attest.

        - `type: optional "attested_device_actor"`

          default: attested_device_actor

        - `external_client_id: string`

        - `kid_hash: string`

        - `ip_address: optional string or null`

        - `user_agent: optional string or null`

    - `provider: "bedrock" or "foundry" or "gateway" or 3 more`

      The inference provider the configuration selects after the update.

      - `"bedrock"`

      - `"foundry"`

      - `"gateway"`

      - `"mantle"`

      - `"unspecified"`

      - `"vertex"`

    - `status: "active" or "disabled" or "unspecified"`

      Whether the configuration is active (delivered to members' desktop apps) or disabled after the update.

      - `"active"`

      - `"disabled"`

      - `"unspecified"`

    - `version: number`

      The configuration's version number after the update. It starts at 1 and increases by one each time the content or status changes.

    - `id: optional string`

      Unique identifier for the activity e.g. 'activity_abcd1234'

    - `created_at: optional string`

      When this activity occurred.

      format: date-time

    - `endpoint_changes: optional array of object`

      The endpoint settings -- inference endpoint, identity provider endpoints, telemetry collector, managed MCP servers, banner links (organization-wide and per group) -- whose value the update added, changed or removed, by setting path, each with the host it pointed at before and after. On the configuration's first version this lists every endpoint setting it states. Host lists that are not URLs are not endpoint entries: the workspace egress allowlist is reported under local_execution_settings_changed, extra sign-in redirect referrer hosts are not reported.

      - `host: string`

        The host the setting points at after the update, in the same form. Empty when the update removed the setting, or when its value has no recognisable host name. Equal to previous_host when another part of the URL (such as a tenant path) changed.

      - `previous_host: string`

        The host the setting pointed at before the update: a lower-case host name or IP literal, with the port when it is not 443 -- never a path or query string. Empty when the setting was not set before the update, or when its stored value has no recognisable host name.

      - `setting: string`

        The setting, by path: "inference.baseUrl", "inference.credential.ssoStartUrl", "inference.credential.oidc.issuer", ".authorizationUrl", ".tokenUrl" or ".resource", "otlp.endpoint", "banner.linkUrl", "mcp.managedServers["<server name>"].url" or "group_settings["<group id>"].banner.linkUrl" (a list element is named in brackets by its JSON-quoted name).

    - `identity_settings_changed: optional array of string`

      The settings that are not URLs but decide whose provider, project, account, tenant or client members' desktop apps use -- the provider itself ("inference.provider"), its region, the Vertex AI project, the Azure AI Foundry resource and tenant, the Bedrock sign-in account, role and region, the credential kind, the AWS region handed to a credential helper program, and the OAuth / OIDC / workforce client ids, audience and billing project; and, outside the inference settings, which preset a managed MCP server is, its search provider, tenant, client, cloud and scope ("mcp.managedServers["<server name>"].tenantId") and the claude.ai import client id ("claudeAiImport.oauthClientId") -- whose value the update added, changed or removed, given by setting path; the values themselves are never included. On the configuration's first version this lists every such setting it states.

    - `local_execution_settings_changed: optional array of string`

      The settings naming something on members' machines -- a credential helper program, a local MCP server's command, arguments or environment helper, a headers helper, a cloud SDK directory, file, CLI or named profile --, deciding what may run there without asking or where it may connect -- a managed server's tool permissions and sign-in mode, the local-server and always-allow switches, extension loading and signing, auto mode, the disabled built-in tools, the workspace egress allowlist -- or deciding which managed servers a group's members are given ("group_settings["<group id>"].mcp.managedServers", and "group_settings.entries" for the groups' priority order), whose value the update added, changed or removed, given by setting path, e.g. "inference.credential.command", "mcp.localStdioEnabled" or "mcp.managedServers["<server name>"].toolPolicy", organization-wide and per group; the values themselves are never included. On the configuration's first version this lists every such setting it states.

    - `organization_id: optional string or null`

      Organization ID this activity is associated with

    - `organization_uuid: optional string or null`

      Organization UUID where the activity occurred. Null when the activity is not tied to an organization (for example, login and logout events or calls to the Compliance API).

  - `ClaudeDirectoryCaseCreated object`

    A member of the organization opened a case in the Claude directory, such as a request for Verified status or an appeal of a directory decision.

    - `type: optional "claude_directory_case_created"`

      default: claude_directory_case_created

    - `actor: APIActor or UserActor or UnauthenticatedUserActor or 9 more`

      - `APIActor object`

        - `type: optional "api_actor"`

          default: api_actor

        - `api_key_id: string`

        - `ip_address: string`

        - `user_agent: string`

      - `UserActor object`

        - `type: optional "user_actor"`

          default: user_actor

        - `email_address: string`

          format: email

        - `ip_address: string`

        - `user_agent: string`

        - `user_id: string`

      - `UnauthenticatedUserActor object`

        - `type: optional "unauthenticated_user_actor"`

          default: unauthenticated_user_actor

        - `ip_address: string`

        - `user_agent: string`

        - `unauthenticated_email_address: optional string or null`

          format: email

      - `AnthropicActor object`

        - `type: optional "anthropic_actor"`

          default: anthropic_actor

        - `email_address: optional string or null`

          format: email

      - `SystemActor object`

        Automated background processing performed by Anthropic systems, acting
        without a user or customer credential.

        - `type: optional "system_actor"`

          default: system_actor

        - `service: optional string or null`

          Name of the automated process that performed the action, when known.

      - `AgentActor object`

        An agent acting under its own identity rather than a user's.

        - `type: optional "agent_actor"`

          default: agent_actor

        - `agent_id: string`

          The agent's ID, such as "cagt_01HX...".

      - `AdminAPIKeyActor object`

        - `type: optional "admin_api_key_actor"`

          default: admin_api_key_actor

        - `admin_api_key_id: string`

        - `ip_address: string`

        - `user_agent: string`

      - `ServiceAccountActor object`

        - `type: optional "service_account_actor"`

          default: service_account_actor

        - `ip_address: string`

        - `service_account_id: string`

        - `user_agent: string`

      - `ScimDirectorySyncActor object`

        - `type: optional "scim_directory_sync_actor"`

          default: scim_directory_sync_actor

        - `directory_id: string`

        - `workos_event_id: string`

        - `idp_connection_type: optional string or null`

      - `FederatedIdentityActor object`

        A federated external workload authenticated via a verified OIDC token.

        Carries the verified issuer, subject, and audience claims from the
        presented JWT.

        - `type: optional "federated_identity_actor"`

          default: federated_identity_actor

        - `issuer: string`

        - `subject: string`

        - `audience: optional array of string`

        - `ip_address: optional string or null`

        - `user_agent: optional string or null`

      - `FederatedActor object`

        An external identity asserted by a trusted provider — a cloud-provider
        gateway or a customer-registered federation issuer — acting without an
        Anthropic-provisioned account or service account.

        - `type: optional "federated_actor"`

          default: federated_actor

        - `provider: Aws or Azure or Gcp or Oidc`

          - `Aws object`

            Asserting party: the AWS account the organization is bound to.

            - `type: optional "aws"`

              default: aws

            - `account_id: string`

            - `signed_principal: string`

              The AWS-signed ARN of the IAM principal that requested the token.

          - `Azure object`

            Asserting party: the Azure subscription the organization is bound to.

            - `type: optional "azure"`

              default: azure

            - `subscription_id: string`

          - `Gcp object`

            Asserting party: the GCP project the organization is bound to.

            - `type: optional "gcp"`

              default: gcp

            - `project_number: string`

          - `Oidc object`

            Asserting party: a customer-registered OIDC federation issuer.

            - `type: optional "oidc"`

              default: oidc

            - `issuer: optional string or null`

              The federation issuer's URL. Null when the presented credential failed verification.

        - `ip_address: optional string or null`

        - `subject: optional string or null`

          The provider's verified identifier for the caller; its form depends on the provider.

        - `user_agent: optional string or null`

      - `AttestedDeviceActor object`

        An attested mobile device authenticated via Apple App Attest.

        - `type: optional "attested_device_actor"`

          default: attested_device_actor

        - `external_client_id: string`

        - `kid_hash: string`

        - `ip_address: optional string or null`

        - `user_agent: optional string or null`

    - `case_id: string`

      The case that was opened, e.g. "dcas_01HX...".

    - `case_type: "appeal" or "oauth_app_review" or "unspecified" or 2 more`

      What the case asks for.

      - `"appeal"`

      - `"oauth_app_review"`

      - `"unspecified"`

      - `"upload_hosts_request"`

      - `"verified_request"`

    - `id: optional string`

      Unique identifier for the activity e.g. 'activity_abcd1234'

    - `created_at: optional string`

      When this activity occurred.

      format: date-time

    - `organization_id: optional string or null`

      Organization ID this activity is associated with

    - `organization_uuid: optional string or null`

      Organization UUID where the activity occurred. Null when the activity is not tied to an organization (for example, login and logout events or calls to the Compliance API).

  - `ClaudeDirectoryCaseReplied object`

    A member of the organization replied to one of the organization's open cases in the Claude directory.

    - `type: optional "claude_directory_case_replied"`

      default: claude_directory_case_replied

    - `actor: APIActor or UserActor or UnauthenticatedUserActor or 9 more`

      - `APIActor object`

        - `type: optional "api_actor"`

          default: api_actor

        - `api_key_id: string`

        - `ip_address: string`

        - `user_agent: string`

      - `UserActor object`

        - `type: optional "user_actor"`

          default: user_actor

        - `email_address: string`

          format: email

        - `ip_address: string`

        - `user_agent: string`

        - `user_id: string`

      - `UnauthenticatedUserActor object`

        - `type: optional "unauthenticated_user_actor"`

          default: unauthenticated_user_actor

        - `ip_address: string`

        - `user_agent: string`

        - `unauthenticated_email_address: optional string or null`

          format: email

      - `AnthropicActor object`

        - `type: optional "anthropic_actor"`

          default: anthropic_actor

        - `email_address: optional string or null`

          format: email

      - `SystemActor object`

        Automated background processing performed by Anthropic systems, acting
        without a user or customer credential.

        - `type: optional "system_actor"`

          default: system_actor

        - `service: optional string or null`

          Name of the automated process that performed the action, when known.

      - `AgentActor object`

        An agent acting under its own identity rather than a user's.

        - `type: optional "agent_actor"`

          default: agent_actor

        - `agent_id: string`

          The agent's ID, such as "cagt_01HX...".

      - `AdminAPIKeyActor object`

        - `type: optional "admin_api_key_actor"`

          default: admin_api_key_actor

        - `admin_api_key_id: string`

        - `ip_address: string`

        - `user_agent: string`

      - `ServiceAccountActor object`

        - `type: optional "service_account_actor"`

          default: service_account_actor

        - `ip_address: string`

        - `service_account_id: string`

        - `user_agent: string`

      - `ScimDirectorySyncActor object`

        - `type: optional "scim_directory_sync_actor"`

          default: scim_directory_sync_actor

        - `directory_id: string`

        - `workos_event_id: string`

        - `idp_connection_type: optional string or null`

      - `FederatedIdentityActor object`

        A federated external workload authenticated via a verified OIDC token.

        Carries the verified issuer, subject, and audience claims from the
        presented JWT.

        - `type: optional "federated_identity_actor"`

          default: federated_identity_actor

        - `issuer: string`

        - `subject: string`

        - `audience: optional array of string`

        - `ip_address: optional string or null`

        - `user_agent: optional string or null`

      - `FederatedActor object`

        An external identity asserted by a trusted provider — a cloud-provider
        gateway or a customer-registered federation issuer — acting without an
        Anthropic-provisioned account or service account.

        - `type: optional "federated_actor"`

          default: federated_actor

        - `provider: Aws or Azure or Gcp or Oidc`

          - `Aws object`

            Asserting party: the AWS account the organization is bound to.

            - `type: optional "aws"`

              default: aws

            - `account_id: string`

            - `signed_principal: string`

              The AWS-signed ARN of the IAM principal that requested the token.

          - `Azure object`

            Asserting party: the Azure subscription the organization is bound to.

            - `type: optional "azure"`

              default: azure

            - `subscription_id: string`

          - `Gcp object`

            Asserting party: the GCP project the organization is bound to.

            - `type: optional "gcp"`

              default: gcp

            - `project_number: string`

          - `Oidc object`

            Asserting party: a customer-registered OIDC federation issuer.

            - `type: optional "oidc"`

              default: oidc

            - `issuer: optional string or null`

              The federation issuer's URL. Null when the presented credential failed verification.

        - `ip_address: optional string or null`

        - `subject: optional string or null`

          The provider's verified identifier for the caller; its form depends on the provider.

        - `user_agent: optional string or null`

      - `AttestedDeviceActor object`

        An attested mobile device authenticated via Apple App Attest.

        - `type: optional "attested_device_actor"`

          default: attested_device_actor

        - `external_client_id: string`

        - `kid_hash: string`

        - `ip_address: optional string or null`

        - `user_agent: optional string or null`

    - `case_id: string`

      The case that was replied to, e.g. "dcas_01HX...".

    - `case_type: "appeal" or "unspecified" or "upload_hosts_request" or "verified_request"`

      What the case asks for.

      - `"appeal"`

      - `"unspecified"`

      - `"upload_hosts_request"`

      - `"verified_request"`

    - `id: optional string`

      Unique identifier for the activity e.g. 'activity_abcd1234'

    - `created_at: optional string`

      When this activity occurred.

      format: date-time

    - `organization_id: optional string or null`

      Organization ID this activity is associated with

    - `organization_uuid: optional string or null`

      Organization UUID where the activity occurred. Null when the activity is not tied to an organization (for example, login and logout events or calls to the Compliance API).

  - `ClaudeDirectoryDomainAdded object`

    An organization added a domain name it intends to prove it controls; this is separate from the organization's email domains.

    - `type: optional "claude_directory_domain_added"`

      default: claude_directory_domain_added

    - `actor: APIActor or UserActor or UnauthenticatedUserActor or 9 more`

      - `APIActor object`

        - `type: optional "api_actor"`

          default: api_actor

        - `api_key_id: string`

        - `ip_address: string`

        - `user_agent: string`

      - `UserActor object`

        - `type: optional "user_actor"`

          default: user_actor

        - `email_address: string`

          format: email

        - `ip_address: string`

        - `user_agent: string`

        - `user_id: string`

      - `UnauthenticatedUserActor object`

        - `type: optional "unauthenticated_user_actor"`

          default: unauthenticated_user_actor

        - `ip_address: string`

        - `user_agent: string`

        - `unauthenticated_email_address: optional string or null`

          format: email

      - `AnthropicActor object`

        - `type: optional "anthropic_actor"`

          default: anthropic_actor

        - `email_address: optional string or null`

          format: email

      - `SystemActor object`

        Automated background processing performed by Anthropic systems, acting
        without a user or customer credential.

        - `type: optional "system_actor"`

          default: system_actor

        - `service: optional string or null`

          Name of the automated process that performed the action, when known.

      - `AgentActor object`

        An agent acting under its own identity rather than a user's.

        - `type: optional "agent_actor"`

          default: agent_actor

        - `agent_id: string`

          The agent's ID, such as "cagt_01HX...".

      - `AdminAPIKeyActor object`

        - `type: optional "admin_api_key_actor"`

          default: admin_api_key_actor

        - `admin_api_key_id: string`

        - `ip_address: string`

        - `user_agent: string`

      - `ServiceAccountActor object`

        - `type: optional "service_account_actor"`

          default: service_account_actor

        - `ip_address: string`

        - `service_account_id: string`

        - `user_agent: string`

      - `ScimDirectorySyncActor object`

        - `type: optional "scim_directory_sync_actor"`

          default: scim_directory_sync_actor

        - `directory_id: string`

        - `workos_event_id: string`

        - `idp_connection_type: optional string or null`

      - `FederatedIdentityActor object`

        A federated external workload authenticated via a verified OIDC token.

        Carries the verified issuer, subject, and audience claims from the
        presented JWT.

        - `type: optional "federated_identity_actor"`

          default: federated_identity_actor

        - `issuer: string`

        - `subject: string`

        - `audience: optional array of string`

        - `ip_address: optional string or null`

        - `user_agent: optional string or null`

      - `FederatedActor object`

        An external identity asserted by a trusted provider — a cloud-provider
        gateway or a customer-registered federation issuer — acting without an
        Anthropic-provisioned account or service account.

        - `type: optional "federated_actor"`

          default: federated_actor

        - `provider: Aws or Azure or Gcp or Oidc`

          - `Aws object`

            Asserting party: the AWS account the organization is bound to.

            - `type: optional "aws"`

              default: aws

            - `account_id: string`

            - `signed_principal: string`

              The AWS-signed ARN of the IAM principal that requested the token.

          - `Azure object`

            Asserting party: the Azure subscription the organization is bound to.

            - `type: optional "azure"`

              default: azure

            - `subscription_id: string`

          - `Gcp object`

            Asserting party: the GCP project the organization is bound to.

            - `type: optional "gcp"`

              default: gcp

            - `project_number: string`

          - `Oidc object`

            Asserting party: a customer-registered OIDC federation issuer.

            - `type: optional "oidc"`

              default: oidc

            - `issuer: optional string or null`

              The federation issuer's URL. Null when the presented credential failed verification.

        - `ip_address: optional string or null`

        - `subject: optional string or null`

          The provider's verified identifier for the caller; its form depends on the provider.

        - `user_agent: optional string or null`

      - `AttestedDeviceActor object`

        An attested mobile device authenticated via Apple App Attest.

        - `type: optional "attested_device_actor"`

          default: attested_device_actor

        - `external_client_id: string`

        - `kid_hash: string`

        - `ip_address: optional string or null`

        - `user_agent: optional string or null`

    - `domain: string`

      The domain name that was added, e.g. "example.com".

    - `id: optional string`

      Unique identifier for the activity e.g. 'activity_abcd1234'

    - `created_at: optional string`

      When this activity occurred.

      format: date-time

    - `organization_id: optional string or null`

      Organization ID this activity is associated with

    - `organization_uuid: optional string or null`

      Organization UUID where the activity occurred. Null when the activity is not tied to an organization (for example, login and logout events or calls to the Compliance API).

  - `ClaudeDirectoryDomainChecked object`

    A check was made of whether an organization controls a domain name it added; this is separate from the organization's email domains.

    - `type: optional "claude_directory_domain_checked"`

      default: claude_directory_domain_checked

    - `actor: APIActor or UserActor or UnauthenticatedUserActor or 9 more`

      - `APIActor object`

        - `type: optional "api_actor"`

          default: api_actor

        - `api_key_id: string`

        - `ip_address: string`

        - `user_agent: string`

      - `UserActor object`

        - `type: optional "user_actor"`

          default: user_actor

        - `email_address: string`

          format: email

        - `ip_address: string`

        - `user_agent: string`

        - `user_id: string`

      - `UnauthenticatedUserActor object`

        - `type: optional "unauthenticated_user_actor"`

          default: unauthenticated_user_actor

        - `ip_address: string`

        - `user_agent: string`

        - `unauthenticated_email_address: optional string or null`

          format: email

      - `AnthropicActor object`

        - `type: optional "anthropic_actor"`

          default: anthropic_actor

        - `email_address: optional string or null`

          format: email

      - `SystemActor object`

        Automated background processing performed by Anthropic systems, acting
        without a user or customer credential.

        - `type: optional "system_actor"`

          default: system_actor

        - `service: optional string or null`

          Name of the automated process that performed the action, when known.

      - `AgentActor object`

        An agent acting under its own identity rather than a user's.

        - `type: optional "agent_actor"`

          default: agent_actor

        - `agent_id: string`

          The agent's ID, such as "cagt_01HX...".

      - `AdminAPIKeyActor object`

        - `type: optional "admin_api_key_actor"`

          default: admin_api_key_actor

        - `admin_api_key_id: string`

        - `ip_address: string`

        - `user_agent: string`

      - `ServiceAccountActor object`

        - `type: optional "service_account_actor"`

          default: service_account_actor

        - `ip_address: string`

        - `service_account_id: string`

        - `user_agent: string`

      - `ScimDirectorySyncActor object`

        - `type: optional "scim_directory_sync_actor"`

          default: scim_directory_sync_actor

        - `directory_id: string`

        - `workos_event_id: string`

        - `idp_connection_type: optional string or null`

      - `FederatedIdentityActor object`

        A federated external workload authenticated via a verified OIDC token.

        Carries the verified issuer, subject, and audience claims from the
        presented JWT.

        - `type: optional "federated_identity_actor"`

          default: federated_identity_actor

        - `issuer: string`

        - `subject: string`

        - `audience: optional array of string`

        - `ip_address: optional string or null`

        - `user_agent: optional string or null`

      - `FederatedActor object`

        An external identity asserted by a trusted provider — a cloud-provider
        gateway or a customer-registered federation issuer — acting without an
        Anthropic-provisioned account or service account.

        - `type: optional "federated_actor"`

          default: federated_actor

        - `provider: Aws or Azure or Gcp or Oidc`

          - `Aws object`

            Asserting party: the AWS account the organization is bound to.

            - `type: optional "aws"`

              default: aws

            - `account_id: string`

            - `signed_principal: string`

              The AWS-signed ARN of the IAM principal that requested the token.

          - `Azure object`

            Asserting party: the Azure subscription the organization is bound to.

            - `type: optional "azure"`

              default: azure

            - `subscription_id: string`

          - `Gcp object`

            Asserting party: the GCP project the organization is bound to.

            - `type: optional "gcp"`

              default: gcp

            - `project_number: string`

          - `Oidc object`

            Asserting party: a customer-registered OIDC federation issuer.

            - `type: optional "oidc"`

              default: oidc

            - `issuer: optional string or null`

              The federation issuer's URL. Null when the presented credential failed verification.

        - `ip_address: optional string or null`

        - `subject: optional string or null`

          The provider's verified identifier for the caller; its form depends on the provider.

        - `user_agent: optional string or null`

      - `AttestedDeviceActor object`

        An attested mobile device authenticated via Apple App Attest.

        - `type: optional "attested_device_actor"`

          default: attested_device_actor

        - `external_client_id: string`

        - `kid_hash: string`

        - `ip_address: optional string or null`

        - `user_agent: optional string or null`

    - `domain: string`

      The domain name that was checked, e.g. "example.com".

    - `method: "dns_txt" or "unspecified"`

      How the domain name was checked. `dns_txt`: by looking for a DNS TXT record for the domain name.

      - `"dns_txt"`

      - `"unspecified"`

    - `result: "could_not_check" or "not_proven" or "proven" or "unspecified"`

      What the check found. `proven`: the DNS TXT record that proves control was found. `not_proven`: the check got a usable answer from the domain's DNS, and that record was not in it. `could_not_check`: the check got no usable answer from the domain's DNS; this says nothing about who controls the domain name.

      - `"could_not_check"`

      - `"not_proven"`

      - `"proven"`

      - `"unspecified"`

    - `id: optional string`

      Unique identifier for the activity e.g. 'activity_abcd1234'

    - `created_at: optional string`

      When this activity occurred.

      format: date-time

    - `organization_id: optional string or null`

      Organization ID this activity is associated with

    - `organization_uuid: optional string or null`

      Organization UUID where the activity occurred. Null when the activity is not tied to an organization (for example, login and logout events or calls to the Compliance API).

    - `proven_after_check: optional boolean or null`

      Whether the domain name is proven after this check. This can differ from `result`: a domain name that an earlier check proved can stay proven when this check does not find the proof.

  - `ClaudeDirectoryDomainRemoved object`

    An organization removed a domain name it had added; this is separate from the organization's email domains. Also recorded when an organization adds again a domain name that it did not prove in the time allowed: the name is removed and added anew, so a `claude_directory_domain_added` record for the same name is created just after this one.

    - `type: optional "claude_directory_domain_removed"`

      default: claude_directory_domain_removed

    - `actor: APIActor or UserActor or UnauthenticatedUserActor or 9 more`

      - `APIActor object`

        - `type: optional "api_actor"`

          default: api_actor

        - `api_key_id: string`

        - `ip_address: string`

        - `user_agent: string`

      - `UserActor object`

        - `type: optional "user_actor"`

          default: user_actor

        - `email_address: string`

          format: email

        - `ip_address: string`

        - `user_agent: string`

        - `user_id: string`

      - `UnauthenticatedUserActor object`

        - `type: optional "unauthenticated_user_actor"`

          default: unauthenticated_user_actor

        - `ip_address: string`

        - `user_agent: string`

        - `unauthenticated_email_address: optional string or null`

          format: email

      - `AnthropicActor object`

        - `type: optional "anthropic_actor"`

          default: anthropic_actor

        - `email_address: optional string or null`

          format: email

      - `SystemActor object`

        Automated background processing performed by Anthropic systems, acting
        without a user or customer credential.

        - `type: optional "system_actor"`

          default: system_actor

        - `service: optional string or null`

          Name of the automated process that performed the action, when known.

      - `AgentActor object`

        An agent acting under its own identity rather than a user's.

        - `type: optional "agent_actor"`

          default: agent_actor

        - `agent_id: string`

          The agent's ID, such as "cagt_01HX...".

      - `AdminAPIKeyActor object`

        - `type: optional "admin_api_key_actor"`

          default: admin_api_key_actor

        - `admin_api_key_id: string`

        - `ip_address: string`

        - `user_agent: string`

      - `ServiceAccountActor object`

        - `type: optional "service_account_actor"`

          default: service_account_actor

        - `ip_address: string`

        - `service_account_id: string`

        - `user_agent: string`

      - `ScimDirectorySyncActor object`

        - `type: optional "scim_directory_sync_actor"`

          default: scim_directory_sync_actor

        - `directory_id: string`

        - `workos_event_id: string`

        - `idp_connection_type: optional string or null`

      - `FederatedIdentityActor object`

        A federated external workload authenticated via a verified OIDC token.

        Carries the verified issuer, subject, and audience claims from the
        presented JWT.

        - `type: optional "federated_identity_actor"`

          default: federated_identity_actor

        - `issuer: string`

        - `subject: string`

        - `audience: optional array of string`

        - `ip_address: optional string or null`

        - `user_agent: optional string or null`

      - `FederatedActor object`

        An external identity asserted by a trusted provider — a cloud-provider
        gateway or a customer-registered federation issuer — acting without an
        Anthropic-provisioned account or service account.

        - `type: optional "federated_actor"`

          default: federated_actor

        - `provider: Aws or Azure or Gcp or Oidc`

          - `Aws object`

            Asserting party: the AWS account the organization is bound to.

            - `type: optional "aws"`

              default: aws

            - `account_id: string`

            - `signed_principal: string`

              The AWS-signed ARN of the IAM principal that requested the token.

          - `Azure object`

            Asserting party: the Azure subscription the organization is bound to.

            - `type: optional "azure"`

              default: azure

            - `subscription_id: string`

          - `Gcp object`

            Asserting party: the GCP project the organization is bound to.

            - `type: optional "gcp"`

              default: gcp

            - `project_number: string`

          - `Oidc object`

            Asserting party: a customer-registered OIDC federation issuer.

            - `type: optional "oidc"`

              default: oidc

            - `issuer: optional string or null`

              The federation issuer's URL. Null when the presented credential failed verification.

        - `ip_address: optional string or null`

        - `subject: optional string or null`

          The provider's verified identifier for the caller; its form depends on the provider.

        - `user_agent: optional string or null`

      - `AttestedDeviceActor object`

        An attested mobile device authenticated via Apple App Attest.

        - `type: optional "attested_device_actor"`

          default: attested_device_actor

        - `external_client_id: string`

        - `kid_hash: string`

        - `ip_address: optional string or null`

        - `user_agent: optional string or null`

    - `domain: string`

      The domain name that was removed, e.g. "example.com".

    - `id: optional string`

      Unique identifier for the activity e.g. 'activity_abcd1234'

    - `created_at: optional string`

      When this activity occurred.

      format: date-time

    - `organization_id: optional string or null`

      Organization ID this activity is associated with

    - `organization_uuid: optional string or null`

      Organization UUID where the activity occurred. Null when the activity is not tied to an organization (for example, login and logout events or calls to the Compliance API).

  - `ClaudeEnterpriseUpgradeCreditUpdated object`

    An organization admin cancelled, or turned back on, the monthly usage credit the organization receives for upgrading from the Team plan to the Enterprise plan, together with the recurring monthly charge that accompanies it.

    - `type: optional "claude_enterprise_upgrade_credit_updated"`

      default: claude_enterprise_upgrade_credit_updated

    - `action: "cancelled" or "resumed" or "unspecified"`

      Whether the credit was cancelled or turned back on

      - `"cancelled"`

      - `"resumed"`

      - `"unspecified"`

    - `actor: APIActor or UserActor or UnauthenticatedUserActor or 9 more`

      - `APIActor object`

        - `type: optional "api_actor"`

          default: api_actor

        - `api_key_id: string`

        - `ip_address: string`

        - `user_agent: string`

      - `UserActor object`

        - `type: optional "user_actor"`

          default: user_actor

        - `email_address: string`

          format: email

        - `ip_address: string`

        - `user_agent: string`

        - `user_id: string`

      - `UnauthenticatedUserActor object`

        - `type: optional "unauthenticated_user_actor"`

          default: unauthenticated_user_actor

        - `ip_address: string`

        - `user_agent: string`

        - `unauthenticated_email_address: optional string or null`

          format: email

      - `AnthropicActor object`

        - `type: optional "anthropic_actor"`

          default: anthropic_actor

        - `email_address: optional string or null`

          format: email

      - `SystemActor object`

        Automated background processing performed by Anthropic systems, acting
        without a user or customer credential.

        - `type: optional "system_actor"`

          default: system_actor

        - `service: optional string or null`

          Name of the automated process that performed the action, when known.

      - `AgentActor object`

        An agent acting under its own identity rather than a user's.

        - `type: optional "agent_actor"`

          default: agent_actor

        - `agent_id: string`

          The agent's ID, such as "cagt_01HX...".

      - `AdminAPIKeyActor object`

        - `type: optional "admin_api_key_actor"`

          default: admin_api_key_actor

        - `admin_api_key_id: string`

        - `ip_address: string`

        - `user_agent: string`

      - `ServiceAccountActor object`

        - `type: optional "service_account_actor"`

          default: service_account_actor

        - `ip_address: string`

        - `service_account_id: string`

        - `user_agent: string`

      - `ScimDirectorySyncActor object`

        - `type: optional "scim_directory_sync_actor"`

          default: scim_directory_sync_actor

        - `directory_id: string`

        - `workos_event_id: string`

        - `idp_connection_type: optional string or null`

      - `FederatedIdentityActor object`

        A federated external workload authenticated via a verified OIDC token.

        Carries the verified issuer, subject, and audience claims from the
        presented JWT.

        - `type: optional "federated_identity_actor"`

          default: federated_identity_actor

        - `issuer: string`

        - `subject: string`

        - `audience: optional array of string`

        - `ip_address: optional string or null`

        - `user_agent: optional string or null`

      - `FederatedActor object`

        An external identity asserted by a trusted provider — a cloud-provider
        gateway or a customer-registered federation issuer — acting without an
        Anthropic-provisioned account or service account.

        - `type: optional "federated_actor"`

          default: federated_actor

        - `provider: Aws or Azure or Gcp or Oidc`

          - `Aws object`

            Asserting party: the AWS account the organization is bound to.

            - `type: optional "aws"`

              default: aws

            - `account_id: string`

            - `signed_principal: string`

              The AWS-signed ARN of the IAM principal that requested the token.

          - `Azure object`

            Asserting party: the Azure subscription the organization is bound to.

            - `type: optional "azure"`

              default: azure

            - `subscription_id: string`

          - `Gcp object`

            Asserting party: the GCP project the organization is bound to.

            - `type: optional "gcp"`

              default: gcp

            - `project_number: string`

          - `Oidc object`

            Asserting party: a customer-registered OIDC federation issuer.

            - `type: optional "oidc"`

              default: oidc

            - `issuer: optional string or null`

              The federation issuer's URL. Null when the presented credential failed verification.

        - `ip_address: optional string or null`

        - `subject: optional string or null`

          The provider's verified identifier for the caller; its form depends on the provider.

        - `user_agent: optional string or null`

      - `AttestedDeviceActor object`

        An attested mobile device authenticated via Apple App Attest.

        - `type: optional "attested_device_actor"`

          default: attested_device_actor

        - `external_client_id: string`

        - `kid_hash: string`

        - `ip_address: optional string or null`

        - `user_agent: optional string or null`

    - `id: optional string`

      Unique identifier for the activity e.g. 'activity_abcd1234'

    - `created_at: optional string`

      When this activity occurred.

      format: date-time

    - `organization_id: optional string or null`

      Organization ID this activity is associated with

    - `organization_uuid: optional string or null`

      Organization UUID where the activity occurred. Null when the activity is not tied to an organization (for example, login and logout events or calls to the Compliance API).

  - `ClaudeFileAccessFailed object`

    A user was denied access to a file in Claude.ai.

    - `type: optional "claude_file_access_failed"`

      default: claude_file_access_failed

    - `actor: APIActor or UserActor or UnauthenticatedUserActor or 9 more`

      - `APIActor object`

        - `type: optional "api_actor"`

          default: api_actor

        - `api_key_id: string`

        - `ip_address: string`

        - `user_agent: string`

      - `UserActor object`

        - `type: optional "user_actor"`

          default: user_actor

        - `email_address: string`

          format: email

        - `ip_address: string`

        - `user_agent: string`

        - `user_id: string`

      - `UnauthenticatedUserActor object`

        - `type: optional "unauthenticated_user_actor"`

          default: unauthenticated_user_actor

        - `ip_address: string`

        - `user_agent: string`

        - `unauthenticated_email_address: optional string or null`

          format: email

      - `AnthropicActor object`

        - `type: optional "anthropic_actor"`

          default: anthropic_actor

        - `email_address: optional string or null`

          format: email

      - `SystemActor object`

        Automated background processing performed by Anthropic systems, acting
        without a user or customer credential.

        - `type: optional "system_actor"`

          default: system_actor

        - `service: optional string or null`

          Name of the automated process that performed the action, when known.

      - `AgentActor object`

        An agent acting under its own identity rather than a user's.

        - `type: optional "agent_actor"`

          default: agent_actor

        - `agent_id: string`

          The agent's ID, such as "cagt_01HX...".

      - `AdminAPIKeyActor object`

        - `type: optional "admin_api_key_actor"`

          default: admin_api_key_actor

        - `admin_api_key_id: string`

        - `ip_address: string`

        - `user_agent: string`

      - `ServiceAccountActor object`

        - `type: optional "service_account_actor"`

          default: service_account_actor

        - `ip_address: string`

        - `service_account_id: string`

        - `user_agent: string`

      - `ScimDirectorySyncActor object`

        - `type: optional "scim_directory_sync_actor"`

          default: scim_directory_sync_actor

        - `directory_id: string`

        - `workos_event_id: string`

        - `idp_connection_type: optional string or null`

      - `FederatedIdentityActor object`

        A federated external workload authenticated via a verified OIDC token.

        Carries the verified issuer, subject, and audience claims from the
        presented JWT.

        - `type: optional "federated_identity_actor"`

          default: federated_identity_actor

        - `issuer: string`

        - `subject: string`

        - `audience: optional array of string`

        - `ip_address: optional string or null`

        - `user_agent: optional string or null`

      - `FederatedActor object`

        An external identity asserted by a trusted provider — a cloud-provider
        gateway or a customer-registered federation issuer — acting without an
        Anthropic-provisioned account or service account.

        - `type: optional "federated_actor"`

          default: federated_actor

        - `provider: Aws or Azure or Gcp or Oidc`

          - `Aws object`

            Asserting party: the AWS account the organization is bound to.

            - `type: optional "aws"`

              default: aws

            - `account_id: string`

            - `signed_principal: string`

              The AWS-signed ARN of the IAM principal that requested the token.

          - `Azure object`

            Asserting party: the Azure subscription the organization is bound to.

            - `type: optional "azure"`

              default: azure

            - `subscription_id: string`

          - `Gcp object`

            Asserting party: the GCP project the organization is bound to.

            - `type: optional "gcp"`

              default: gcp

            - `project_number: string`

          - `Oidc object`

            Asserting party: a customer-registered OIDC federation issuer.

            - `type: optional "oidc"`

              default: oidc

            - `issuer: optional string or null`

              The federation issuer's URL. Null when the presented credential failed verification.

        - `ip_address: optional string or null`

        - `subject: optional string or null`

          The provider's verified identifier for the caller; its form depends on the provider.

        - `user_agent: optional string or null`

      - `AttestedDeviceActor object`

        An attested mobile device authenticated via Apple App Attest.

        - `type: optional "attested_device_actor"`

          default: attested_device_actor

        - `external_client_id: string`

        - `kid_hash: string`

        - `ip_address: optional string or null`

        - `user_agent: optional string or null`

    - `claude_file_id: string`

      The file the user was denied access to, e.g. "claude_file_01HX...".

    - `id: optional string`

      Unique identifier for the activity e.g. 'activity_abcd1234'

    - `claude_artifact_id: optional string or null`

      The artifact the file was accessed through, if any, e.g. "claude_artifact_01HX...".

    - `claude_project_id: optional string or null`

      The project the file was accessed through, if any, e.g. "claude_proj_01HX...".

    - `created_at: optional string`

      When this activity occurred.

      format: date-time

    - `organization_id: optional string or null`

      Organization ID this activity is associated with

    - `organization_uuid: optional string or null`

      Organization UUID where the activity occurred. Null when the activity is not tied to an organization (for example, login and logout events or calls to the Compliance API).

    - `filename: optional string or null`

      **Deprecated**

      Deprecated — DO NOT USE. Always empty; the file's display name is intentionally omitted.

  - `ClaudeFileExported object`

    A file was exported from Claude to an external storage destination, or a person used a Claude app to download a file from the sandbox of a chat, their own or one shared with them. Downloading several files at once is one activity. A file downloaded by its file ID is recorded as `claude_file_viewed` instead.

    - `type: optional "claude_file_exported"`

      default: claude_file_exported

    - `actor: APIActor or UserActor or UnauthenticatedUserActor or 9 more`

      - `APIActor object`

        - `type: optional "api_actor"`

          default: api_actor

        - `api_key_id: string`

        - `ip_address: string`

        - `user_agent: string`

      - `UserActor object`

        - `type: optional "user_actor"`

          default: user_actor

        - `email_address: string`

          format: email

        - `ip_address: string`

        - `user_agent: string`

        - `user_id: string`

      - `UnauthenticatedUserActor object`

        - `type: optional "unauthenticated_user_actor"`

          default: unauthenticated_user_actor

        - `ip_address: string`

        - `user_agent: string`

        - `unauthenticated_email_address: optional string or null`

          format: email

      - `AnthropicActor object`

        - `type: optional "anthropic_actor"`

          default: anthropic_actor

        - `email_address: optional string or null`

          format: email

      - `SystemActor object`

        Automated background processing performed by Anthropic systems, acting
        without a user or customer credential.

        - `type: optional "system_actor"`

          default: system_actor

        - `service: optional string or null`

          Name of the automated process that performed the action, when known.

      - `AgentActor object`

        An agent acting under its own identity rather than a user's.

        - `type: optional "agent_actor"`

          default: agent_actor

        - `agent_id: string`

          The agent's ID, such as "cagt_01HX...".

      - `AdminAPIKeyActor object`

        - `type: optional "admin_api_key_actor"`

          default: admin_api_key_actor

        - `admin_api_key_id: string`

        - `ip_address: string`

        - `user_agent: string`

      - `ServiceAccountActor object`

        - `type: optional "service_account_actor"`

          default: service_account_actor

        - `ip_address: string`

        - `service_account_id: string`

        - `user_agent: string`

      - `ScimDirectorySyncActor object`

        - `type: optional "scim_directory_sync_actor"`

          default: scim_directory_sync_actor

        - `directory_id: string`

        - `workos_event_id: string`

        - `idp_connection_type: optional string or null`

      - `FederatedIdentityActor object`

        A federated external workload authenticated via a verified OIDC token.

        Carries the verified issuer, subject, and audience claims from the
        presented JWT.

        - `type: optional "federated_identity_actor"`

          default: federated_identity_actor

        - `issuer: string`

        - `subject: string`

        - `audience: optional array of string`

        - `ip_address: optional string or null`

        - `user_agent: optional string or null`

      - `FederatedActor object`

        An external identity asserted by a trusted provider — a cloud-provider
        gateway or a customer-registered federation issuer — acting without an
        Anthropic-provisioned account or service account.

        - `type: optional "federated_actor"`

          default: federated_actor

        - `provider: Aws or Azure or Gcp or Oidc`

          - `Aws object`

            Asserting party: the AWS account the organization is bound to.

            - `type: optional "aws"`

              default: aws

            - `account_id: string`

            - `signed_principal: string`

              The AWS-signed ARN of the IAM principal that requested the token.

          - `Azure object`

            Asserting party: the Azure subscription the organization is bound to.

            - `type: optional "azure"`

              default: azure

            - `subscription_id: string`

          - `Gcp object`

            Asserting party: the GCP project the organization is bound to.

            - `type: optional "gcp"`

              default: gcp

            - `project_number: string`

          - `Oidc object`

            Asserting party: a customer-registered OIDC federation issuer.

            - `type: optional "oidc"`

              default: oidc

            - `issuer: optional string or null`

              The federation issuer's URL. Null when the presented credential failed verification.

        - `ip_address: optional string or null`

        - `subject: optional string or null`

          The provider's verified identifier for the caller; its form depends on the provider.

        - `user_agent: optional string or null`

      - `AttestedDeviceActor object`

        An attested mobile device authenticated via Apple App Attest.

        - `type: optional "attested_device_actor"`

          default: attested_device_actor

        - `external_client_id: string`

        - `kid_hash: string`

        - `ip_address: optional string or null`

        - `user_agent: optional string or null`

    - `export_destination: "connector" or "device" or "google_drive" or "unspecified"`

      The destination the file was exported to.

      - `"connector"`

      - `"device"`

      - `"google_drive"`

      - `"unspecified"`

    - `id: optional string`

      Unique identifier for the activity e.g. 'activity_abcd1234'

    - `claude_chat_id: optional string or null`

      The chat conversation the file was exported from, if the export originated in a chat, e.g. "claude_chat_01HX...".

    - `claude_file_id: optional string or null`

      The exported file, e.g. "claude_file_01HX...", if the file has a stored file record; files that exist only inside a session have no file ID.

    - `created_at: optional string`

      When this activity occurred.

      format: date-time

    - `destination_confirmed: optional boolean or null`

      Whether the destination confirmed that it received the whole file. False means the destination did not confirm receipt of the whole file; some or all of it was sent, and the destination may have kept it. Set when export_destination is connector.

    - `destination_origin: optional string or null`

      Scheme, host and port of the storage the file was sent to, e.g. "https://upload.example.com"; the path and query are never included. If the host could contain a key or token, it is replaced by the connector's listed upload host that it matched, e.g. "*.example.com", or by "credential-redacted.invalid" when that listed host could contain one too; the scheme and port are kept. Set when export_destination is connector, unless the organization has a customer-managed key.

    - `file_sha256: optional string or null`

      SHA-256 digest (lowercase hex) of the exported file's bytes, so an auditor can match the event to a copy of the file; the file itself is never recorded. Set when export_destination is connector, unless the organization has a customer-managed key.

    - `mcp_server_id: optional string or null`

      Tagged ID of the connector (MCP server) the file was sent to, e.g. "mcpsrv_01Ab...". Set when export_destination is connector.

    - `organization_id: optional string or null`

      Organization ID this activity is associated with

    - `organization_uuid: optional string or null`

      Organization UUID where the activity occurred. Null when the activity is not tied to an organization (for example, login and logout events or calls to the Compliance API).

    - `size_bytes: optional number or null`

      Size of the exported file in bytes. Set when export_destination is connector.

    - `filename: string`

      **Deprecated**

      No longer populated. Where `claude_file_id` is present, resolve the name via the Compliance API files endpoint; sandbox and desktop exports carry no file id.

  - `ClaudeFileImported object`

    Claude downloaded a file, or part of one, from a connector.

    - `type: optional "claude_file_imported"`

      default: claude_file_imported

    - `actor: APIActor or UserActor or UnauthenticatedUserActor or 9 more`

      - `APIActor object`

        - `type: optional "api_actor"`

          default: api_actor

        - `api_key_id: string`

        - `ip_address: string`

        - `user_agent: string`

      - `UserActor object`

        - `type: optional "user_actor"`

          default: user_actor

        - `email_address: string`

          format: email

        - `ip_address: string`

        - `user_agent: string`

        - `user_id: string`

      - `UnauthenticatedUserActor object`

        - `type: optional "unauthenticated_user_actor"`

          default: unauthenticated_user_actor

        - `ip_address: string`

        - `user_agent: string`

        - `unauthenticated_email_address: optional string or null`

          format: email

      - `AnthropicActor object`

        - `type: optional "anthropic_actor"`

          default: anthropic_actor

        - `email_address: optional string or null`

          format: email

      - `SystemActor object`

        Automated background processing performed by Anthropic systems, acting
        without a user or customer credential.

        - `type: optional "system_actor"`

          default: system_actor

        - `service: optional string or null`

          Name of the automated process that performed the action, when known.

      - `AgentActor object`

        An agent acting under its own identity rather than a user's.

        - `type: optional "agent_actor"`

          default: agent_actor

        - `agent_id: string`

          The agent's ID, such as "cagt_01HX...".

      - `AdminAPIKeyActor object`

        - `type: optional "admin_api_key_actor"`

          default: admin_api_key_actor

        - `admin_api_key_id: string`

        - `ip_address: string`

        - `user_agent: string`

      - `ServiceAccountActor object`

        - `type: optional "service_account_actor"`

          default: service_account_actor

        - `ip_address: string`

        - `service_account_id: string`

        - `user_agent: string`

      - `ScimDirectorySyncActor object`

        - `type: optional "scim_directory_sync_actor"`

          default: scim_directory_sync_actor

        - `directory_id: string`

        - `workos_event_id: string`

        - `idp_connection_type: optional string or null`

      - `FederatedIdentityActor object`

        A federated external workload authenticated via a verified OIDC token.

        Carries the verified issuer, subject, and audience claims from the
        presented JWT.

        - `type: optional "federated_identity_actor"`

          default: federated_identity_actor

        - `issuer: string`

        - `subject: string`

        - `audience: optional array of string`

        - `ip_address: optional string or null`

        - `user_agent: optional string or null`

      - `FederatedActor object`

        An external identity asserted by a trusted provider — a cloud-provider
        gateway or a customer-registered federation issuer — acting without an
        Anthropic-provisioned account or service account.

        - `type: optional "federated_actor"`

          default: federated_actor

        - `provider: Aws or Azure or Gcp or Oidc`

          - `Aws object`

            Asserting party: the AWS account the organization is bound to.

            - `type: optional "aws"`

              default: aws

            - `account_id: string`

            - `signed_principal: string`

              The AWS-signed ARN of the IAM principal that requested the token.

          - `Azure object`

            Asserting party: the Azure subscription the organization is bound to.

            - `type: optional "azure"`

              default: azure

            - `subscription_id: string`

          - `Gcp object`

            Asserting party: the GCP project the organization is bound to.

            - `type: optional "gcp"`

              default: gcp

            - `project_number: string`

          - `Oidc object`

            Asserting party: a customer-registered OIDC federation issuer.

            - `type: optional "oidc"`

              default: oidc

            - `issuer: optional string or null`

              The federation issuer's URL. Null when the presented credential failed verification.

        - `ip_address: optional string or null`

        - `subject: optional string or null`

          The provider's verified identifier for the caller; its form depends on the provider.

        - `user_agent: optional string or null`

      - `AttestedDeviceActor object`

        An attested mobile device authenticated via Apple App Attest.

        - `type: optional "attested_device_actor"`

          default: attested_device_actor

        - `external_client_id: string`

        - `kid_hash: string`

        - `ip_address: optional string or null`

        - `user_agent: optional string or null`

    - `mcp_server_id: string`

      ID of the connector (MCP server) that the file came from, e.g. "mcpsrv_01Ab...".

    - `size_bytes: number`

      Size of the whole file in bytes.

    - `id: optional string`

      Unique identifier for the activity e.g. 'activity_abcd1234'

    - `claude_chat_id: optional string or null`

      ID of the chat that the file was downloaded for, e.g. "claude_chat_01HX...". Null if it wasn't downloaded for a chat, or if the chat is incognito or couldn't be confirmed.

    - `created_at: optional string`

      When this activity occurred.

      format: date-time

    - `file_sha256: optional string or null`

      SHA-256 digest of the file's contents, in lowercase hex. Null if the file was downloaded in parts, if the download didn't finish, or if the organization has a customer-managed key.

    - `organization_id: optional string or null`

      Organization ID this activity is associated with

    - `organization_uuid: optional string or null`

      Organization UUID where the activity occurred. Null when the activity is not tied to an organization (for example, login and logout events or calls to the Compliance API).

    - `source_origin: optional string or null`

      Scheme, host and port that the file came from, e.g. "https://files.example.com", without the path and query. A host that could contain a key or token appears as its match in the connector's host list, e.g. "*.example.com", or as "credential-redacted.invalid". Null if the organization has a customer-managed key.

  - `ClaudeFileTextExtracted object`

    Text was extracted from a file that a user added, and the file had a Microsoft Purview sensitivity label.

    - `type: optional "claude_file_text_extracted"`

      default: claude_file_text_extracted

    - `actor: APIActor or UserActor or UnauthenticatedUserActor or 9 more`

      - `APIActor object`

        - `type: optional "api_actor"`

          default: api_actor

        - `api_key_id: string`

        - `ip_address: string`

        - `user_agent: string`

      - `UserActor object`

        - `type: optional "user_actor"`

          default: user_actor

        - `email_address: string`

          format: email

        - `ip_address: string`

        - `user_agent: string`

        - `user_id: string`

      - `UnauthenticatedUserActor object`

        - `type: optional "unauthenticated_user_actor"`

          default: unauthenticated_user_actor

        - `ip_address: string`

        - `user_agent: string`

        - `unauthenticated_email_address: optional string or null`

          format: email

      - `AnthropicActor object`

        - `type: optional "anthropic_actor"`

          default: anthropic_actor

        - `email_address: optional string or null`

          format: email

      - `SystemActor object`

        Automated background processing performed by Anthropic systems, acting
        without a user or customer credential.

        - `type: optional "system_actor"`

          default: system_actor

        - `service: optional string or null`

          Name of the automated process that performed the action, when known.

      - `AgentActor object`

        An agent acting under its own identity rather than a user's.

        - `type: optional "agent_actor"`

          default: agent_actor

        - `agent_id: string`

          The agent's ID, such as "cagt_01HX...".

      - `AdminAPIKeyActor object`

        - `type: optional "admin_api_key_actor"`

          default: admin_api_key_actor

        - `admin_api_key_id: string`

        - `ip_address: string`

        - `user_agent: string`

      - `ServiceAccountActor object`

        - `type: optional "service_account_actor"`

          default: service_account_actor

        - `ip_address: string`

        - `service_account_id: string`

        - `user_agent: string`

      - `ScimDirectorySyncActor object`

        - `type: optional "scim_directory_sync_actor"`

          default: scim_directory_sync_actor

        - `directory_id: string`

        - `workos_event_id: string`

        - `idp_connection_type: optional string or null`

      - `FederatedIdentityActor object`

        A federated external workload authenticated via a verified OIDC token.

        Carries the verified issuer, subject, and audience claims from the
        presented JWT.

        - `type: optional "federated_identity_actor"`

          default: federated_identity_actor

        - `issuer: string`

        - `subject: string`

        - `audience: optional array of string`

        - `ip_address: optional string or null`

        - `user_agent: optional string or null`

      - `FederatedActor object`

        An external identity asserted by a trusted provider — a cloud-provider
        gateway or a customer-registered federation issuer — acting without an
        Anthropic-provisioned account or service account.

        - `type: optional "federated_actor"`

          default: federated_actor

        - `provider: Aws or Azure or Gcp or Oidc`

          - `Aws object`

            Asserting party: the AWS account the organization is bound to.

            - `type: optional "aws"`

              default: aws

            - `account_id: string`

            - `signed_principal: string`

              The AWS-signed ARN of the IAM principal that requested the token.

          - `Azure object`

            Asserting party: the Azure subscription the organization is bound to.

            - `type: optional "azure"`

              default: azure

            - `subscription_id: string`

          - `Gcp object`

            Asserting party: the GCP project the organization is bound to.

            - `type: optional "gcp"`

              default: gcp

            - `project_number: string`

          - `Oidc object`

            Asserting party: a customer-registered OIDC federation issuer.

            - `type: optional "oidc"`

              default: oidc

            - `issuer: optional string or null`

              The federation issuer's URL. Null when the presented credential failed verification.

        - `ip_address: optional string or null`

        - `subject: optional string or null`

          The provider's verified identifier for the caller; its form depends on the provider.

        - `user_agent: optional string or null`

      - `AttestedDeviceActor object`

        An attested mobile device authenticated via Apple App Attest.

        - `type: optional "attested_device_actor"`

          default: attested_device_actor

        - `external_client_id: string`

        - `kid_hash: string`

        - `ip_address: optional string or null`

        - `user_agent: optional string or null`

    - `purview_sensitivity_labels: Found or NotApplicable or Unreadable or NotChecked`

      The Microsoft Purview sensitivity labels that the file had when its text was extracted. The original file is not kept, so the record names no file. No record does not mean no label, as the labels of some files are not read. A file that is also uploaded has a separate upload record. The values come from unsigned text inside the file, so they are a signal to alert on and not proof of how the file is classified.

      - `Found object`

        The file's labels were read. If `labels` is empty, every place where a file of this type can store a label was read, and the file has no label other than ones marked disabled or removed.

        - `type: optional "found"`

          default: found

        - `labels: optional array of object`

          The labels that the file applies, in no particular order: at most 16, and no two with the same `label_id` and `entra_tenant_id`. If there is at least one, others may exist, because part of the file could not be read, the file names more than 16, or an ID in it is not a GUID.

          - `label_id: string`

            ID of the label in Microsoft Purview, a lowercase GUID.

          - `entra_tenant_id: optional string or null`

            Directory (tenant) ID of the Microsoft Entra tenant that the label belongs to, a lowercase GUID. Null or absent when the file does not name exactly one tenant for the label, or names something that is not a GUID.

          - `has_protection: optional boolean or null`

            Whether the file says that the label encrypts it. Null or absent when the file does not say.

          - `label_name: optional string or null`

            The name that the file gives the label, at most 256 characters. Returned only in file metadata and on the files of chat messages, not in the Activity Feed. It can differ from the label's display name in Microsoft Purview, so use `label_id` to look that up. Null or absent when no name was recorded, for example because the file stores no usable name or was uploaded before Anthropic began recording names.

          - `set_at: optional string or null`

            When the file says the label was applied, in UTC and whole seconds. Null or absent when it gives no time that can be read.

            format: date-time

      - `NotApplicable object`

        Labels are not read from files of this type, whether or not such a file could hold one.

        - `type: optional "not_applicable"`

          default: not_applicable

      - `Unreadable object`

        No label could be read because of the file itself, for example because it is damaged or in an older Office format such as .doc.

        - `type: optional "unreadable"`

          default: unreadable

      - `NotChecked object`

        The read was not made or not completed for a reason that has nothing to do with the file's content, such as a timeout.

        - `type: optional "not_checked"`

          default: not_checked

    - `id: optional string`

      Unique identifier for the activity e.g. 'activity_abcd1234'

    - `created_at: optional string`

      When this activity occurred.

      format: date-time

    - `organization_id: optional string or null`

      Organization ID this activity is associated with

    - `organization_uuid: optional string or null`

      Organization UUID where the activity occurred. Null when the activity is not tied to an organization (for example, login and logout events or calls to the Compliance API).

  - `ClaudeFileViewed object`

    A user viewed a file in Claude.ai.

    - `type: optional "claude_file_viewed"`

      default: claude_file_viewed

    - `actor: APIActor or UserActor or UnauthenticatedUserActor or 9 more`

      - `APIActor object`

        - `type: optional "api_actor"`

          default: api_actor

        - `api_key_id: string`

        - `ip_address: string`

        - `user_agent: string`

      - `UserActor object`

        - `type: optional "user_actor"`

          default: user_actor

        - `email_address: string`

          format: email

        - `ip_address: string`

        - `user_agent: string`

        - `user_id: string`

      - `UnauthenticatedUserActor object`

        - `type: optional "unauthenticated_user_actor"`

          default: unauthenticated_user_actor

        - `ip_address: string`

        - `user_agent: string`

        - `unauthenticated_email_address: optional string or null`

          format: email

      - `AnthropicActor object`

        - `type: optional "anthropic_actor"`

          default: anthropic_actor

        - `email_address: optional string or null`

          format: email

      - `SystemActor object`

        Automated background processing performed by Anthropic systems, acting
        without a user or customer credential.

        - `type: optional "system_actor"`

          default: system_actor

        - `service: optional string or null`

          Name of the automated process that performed the action, when known.

      - `AgentActor object`

        An agent acting under its own identity rather than a user's.

        - `type: optional "agent_actor"`

          default: agent_actor

        - `agent_id: string`

          The agent's ID, such as "cagt_01HX...".

      - `AdminAPIKeyActor object`

        - `type: optional "admin_api_key_actor"`

          default: admin_api_key_actor

        - `admin_api_key_id: string`

        - `ip_address: string`

        - `user_agent: string`

      - `ServiceAccountActor object`

        - `type: optional "service_account_actor"`

          default: service_account_actor

        - `ip_address: string`

        - `service_account_id: string`

        - `user_agent: string`

      - `ScimDirectorySyncActor object`

        - `type: optional "scim_directory_sync_actor"`

          default: scim_directory_sync_actor

        - `directory_id: string`

        - `workos_event_id: string`

        - `idp_connection_type: optional string or null`

      - `FederatedIdentityActor object`

        A federated external workload authenticated via a verified OIDC token.

        Carries the verified issuer, subject, and audience claims from the
        presented JWT.

        - `type: optional "federated_identity_actor"`

          default: federated_identity_actor

        - `issuer: string`

        - `subject: string`

        - `audience: optional array of string`

        - `ip_address: optional string or null`

        - `user_agent: optional string or null`

      - `FederatedActor object`

        An external identity asserted by a trusted provider — a cloud-provider
        gateway or a customer-registered federation issuer — acting without an
        Anthropic-provisioned account or service account.

        - `type: optional "federated_actor"`

          default: federated_actor

        - `provider: Aws or Azure or Gcp or Oidc`

          - `Aws object`

            Asserting party: the AWS account the organization is bound to.

            - `type: optional "aws"`

              default: aws

            - `account_id: string`

            - `signed_principal: string`

              The AWS-signed ARN of the IAM principal that requested the token.

          - `Azure object`

            Asserting party: the Azure subscription the organization is bound to.

            - `type: optional "azure"`

              default: azure

            - `subscription_id: string`

          - `Gcp object`

            Asserting party: the GCP project the organization is bound to.

            - `type: optional "gcp"`

              default: gcp

            - `project_number: string`

          - `Oidc object`

            Asserting party: a customer-registered OIDC federation issuer.

            - `type: optional "oidc"`

              default: oidc

            - `issuer: optional string or null`

              The federation issuer's URL. Null when the presented credential failed verification.

        - `ip_address: optional string or null`

        - `subject: optional string or null`

          The provider's verified identifier for the caller; its form depends on the provider.

        - `user_agent: optional string or null`

      - `AttestedDeviceActor object`

        An attested mobile device authenticated via Apple App Attest.

        - `type: optional "attested_device_actor"`

          default: attested_device_actor

        - `external_client_id: string`

        - `kid_hash: string`

        - `ip_address: optional string or null`

        - `user_agent: optional string or null`

    - `claude_file_id: string`

      The file that was viewed, e.g. "claude_file_01HX...".

    - `id: optional string`

      Unique identifier for the activity e.g. 'activity_abcd1234'

    - `claude_artifact_id: optional string or null`

      The artifact the file was accessed through, if any, e.g. "claude_artifact_01HX...".

    - `claude_project_id: optional string or null`

      The project the file was accessed through, if any, e.g. "claude_proj_01HX...".

    - `created_at: optional string`

      When this activity occurred.

      format: date-time

    - `organization_id: optional string or null`

      Organization ID this activity is associated with

    - `organization_uuid: optional string or null`

      Organization UUID where the activity occurred. Null when the activity is not tied to an organization (for example, login and logout events or calls to the Compliance API).

    - `filename: optional string or null`

      **Deprecated**

      Deprecated — DO NOT USE. Always empty; the file's display name is intentionally omitted.

  - `ClaudeInsightsAttributionSettingUpdated object`

    An organization admin set the organization's setting that allows Smart Reports to be opened in the rendering that attributes findings to individual, identified members (off: no member can open that rendering). Every write is recorded, so the two values are equal when the setting was written with the value it already had.

    - `type: optional "claude_insights_attribution_setting_updated"`

      default: claude_insights_attribution_setting_updated

    - `actor: APIActor or UserActor or UnauthenticatedUserActor or 9 more`

      - `APIActor object`

        - `type: optional "api_actor"`

          default: api_actor

        - `api_key_id: string`

        - `ip_address: string`

        - `user_agent: string`

      - `UserActor object`

        - `type: optional "user_actor"`

          default: user_actor

        - `email_address: string`

          format: email

        - `ip_address: string`

        - `user_agent: string`

        - `user_id: string`

      - `UnauthenticatedUserActor object`

        - `type: optional "unauthenticated_user_actor"`

          default: unauthenticated_user_actor

        - `ip_address: string`

        - `user_agent: string`

        - `unauthenticated_email_address: optional string or null`

          format: email

      - `AnthropicActor object`

        - `type: optional "anthropic_actor"`

          default: anthropic_actor

        - `email_address: optional string or null`

          format: email

      - `SystemActor object`

        Automated background processing performed by Anthropic systems, acting
        without a user or customer credential.

        - `type: optional "system_actor"`

          default: system_actor

        - `service: optional string or null`

          Name of the automated process that performed the action, when known.

      - `AgentActor object`

        An agent acting under its own identity rather than a user's.

        - `type: optional "agent_actor"`

          default: agent_actor

        - `agent_id: string`

          The agent's ID, such as "cagt_01HX...".

      - `AdminAPIKeyActor object`

        - `type: optional "admin_api_key_actor"`

          default: admin_api_key_actor

        - `admin_api_key_id: string`

        - `ip_address: string`

        - `user_agent: string`

      - `ServiceAccountActor object`

        - `type: optional "service_account_actor"`

          default: service_account_actor

        - `ip_address: string`

        - `service_account_id: string`

        - `user_agent: string`

      - `ScimDirectorySyncActor object`

        - `type: optional "scim_directory_sync_actor"`

          default: scim_directory_sync_actor

        - `directory_id: string`

        - `workos_event_id: string`

        - `idp_connection_type: optional string or null`

      - `FederatedIdentityActor object`

        A federated external workload authenticated via a verified OIDC token.

        Carries the verified issuer, subject, and audience claims from the
        presented JWT.

        - `type: optional "federated_identity_actor"`

          default: federated_identity_actor

        - `issuer: string`

        - `subject: string`

        - `audience: optional array of string`

        - `ip_address: optional string or null`

        - `user_agent: optional string or null`

      - `FederatedActor object`

        An external identity asserted by a trusted provider — a cloud-provider
        gateway or a customer-registered federation issuer — acting without an
        Anthropic-provisioned account or service account.

        - `type: optional "federated_actor"`

          default: federated_actor

        - `provider: Aws or Azure or Gcp or Oidc`

          - `Aws object`

            Asserting party: the AWS account the organization is bound to.

            - `type: optional "aws"`

              default: aws

            - `account_id: string`

            - `signed_principal: string`

              The AWS-signed ARN of the IAM principal that requested the token.

          - `Azure object`

            Asserting party: the Azure subscription the organization is bound to.

            - `type: optional "azure"`

              default: azure

            - `subscription_id: string`

          - `Gcp object`

            Asserting party: the GCP project the organization is bound to.

            - `type: optional "gcp"`

              default: gcp

            - `project_number: string`

          - `Oidc object`

            Asserting party: a customer-registered OIDC federation issuer.

            - `type: optional "oidc"`

              default: oidc

            - `issuer: optional string or null`

              The federation issuer's URL. Null when the presented credential failed verification.

        - `ip_address: optional string or null`

        - `subject: optional string or null`

          The provider's verified identifier for the caller; its form depends on the provider.

        - `user_agent: optional string or null`

      - `AttestedDeviceActor object`

        An attested mobile device authenticated via Apple App Attest.

        - `type: optional "attested_device_actor"`

          default: attested_device_actor

        - `external_client_id: string`

        - `kid_hash: string`

        - `ip_address: optional string or null`

        - `user_agent: optional string or null`

    - `id: optional string`

      Unique identifier for the activity e.g. 'activity_abcd1234'

    - `created_at: optional string`

      When this activity occurred.

      format: date-time

    - `current_value: optional boolean or null`

      Setting value immediately after this write

    - `organization_id: optional string or null`

      Organization ID this activity is associated with

    - `organization_uuid: optional string or null`

      Organization UUID where the activity occurred. Null when the activity is not tied to an organization (for example, login and logout events or calls to the Compliance API).

    - `previous_value: optional boolean or null`

      Setting value immediately before this write

  - `ClaudeInsightsReportArchived object`

    A Smart Report was archived, hiding it from the organization's default report list, by an organization admin or by the delegate who ran it (a member the organization allowed to run reports on a limited scope).

    - `type: optional "claude_insights_report_archived"`

      default: claude_insights_report_archived

    - `actor: APIActor or UserActor or UnauthenticatedUserActor or 9 more`

      - `APIActor object`

        - `type: optional "api_actor"`

          default: api_actor

        - `api_key_id: string`

        - `ip_address: string`

        - `user_agent: string`

      - `UserActor object`

        - `type: optional "user_actor"`

          default: user_actor

        - `email_address: string`

          format: email

        - `ip_address: string`

        - `user_agent: string`

        - `user_id: string`

      - `UnauthenticatedUserActor object`

        - `type: optional "unauthenticated_user_actor"`

          default: unauthenticated_user_actor

        - `ip_address: string`

        - `user_agent: string`

        - `unauthenticated_email_address: optional string or null`

          format: email

      - `AnthropicActor object`

        - `type: optional "anthropic_actor"`

          default: anthropic_actor

        - `email_address: optional string or null`

          format: email

      - `SystemActor object`

        Automated background processing performed by Anthropic systems, acting
        without a user or customer credential.

        - `type: optional "system_actor"`

          default: system_actor

        - `service: optional string or null`

          Name of the automated process that performed the action, when known.

      - `AgentActor object`

        An agent acting under its own identity rather than a user's.

        - `type: optional "agent_actor"`

          default: agent_actor

        - `agent_id: string`

          The agent's ID, such as "cagt_01HX...".

      - `AdminAPIKeyActor object`

        - `type: optional "admin_api_key_actor"`

          default: admin_api_key_actor

        - `admin_api_key_id: string`

        - `ip_address: string`

        - `user_agent: string`

      - `ServiceAccountActor object`

        - `type: optional "service_account_actor"`

          default: service_account_actor

        - `ip_address: string`

        - `service_account_id: string`

        - `user_agent: string`

      - `ScimDirectorySyncActor object`

        - `type: optional "scim_directory_sync_actor"`

          default: scim_directory_sync_actor

        - `directory_id: string`

        - `workos_event_id: string`

        - `idp_connection_type: optional string or null`

      - `FederatedIdentityActor object`

        A federated external workload authenticated via a verified OIDC token.

        Carries the verified issuer, subject, and audience claims from the
        presented JWT.

        - `type: optional "federated_identity_actor"`

          default: federated_identity_actor

        - `issuer: string`

        - `subject: string`

        - `audience: optional array of string`

        - `ip_address: optional string or null`

        - `user_agent: optional string or null`

      - `FederatedActor object`

        An external identity asserted by a trusted provider — a cloud-provider
        gateway or a customer-registered federation issuer — acting without an
        Anthropic-provisioned account or service account.

        - `type: optional "federated_actor"`

          default: federated_actor

        - `provider: Aws or Azure or Gcp or Oidc`

          - `Aws object`

            Asserting party: the AWS account the organization is bound to.

            - `type: optional "aws"`

              default: aws

            - `account_id: string`

            - `signed_principal: string`

              The AWS-signed ARN of the IAM principal that requested the token.

          - `Azure object`

            Asserting party: the Azure subscription the organization is bound to.

            - `type: optional "azure"`

              default: azure

            - `subscription_id: string`

          - `Gcp object`

            Asserting party: the GCP project the organization is bound to.

            - `type: optional "gcp"`

              default: gcp

            - `project_number: string`

          - `Oidc object`

            Asserting party: a customer-registered OIDC federation issuer.

            - `type: optional "oidc"`

              default: oidc

            - `issuer: optional string or null`

              The federation issuer's URL. Null when the presented credential failed verification.

        - `ip_address: optional string or null`

        - `subject: optional string or null`

          The provider's verified identifier for the caller; its form depends on the provider.

        - `user_agent: optional string or null`

      - `AttestedDeviceActor object`

        An attested mobile device authenticated via Apple App Attest.

        - `type: optional "attested_device_actor"`

          default: attested_device_actor

        - `external_client_id: string`

        - `kid_hash: string`

        - `ip_address: optional string or null`

        - `user_agent: optional string or null`

    - `report_id: string`

      The report that was archived, e.g. "insr_01HX...".

    - `id: optional string`

      Unique identifier for the activity e.g. 'activity_abcd1234'

    - `created_at: optional string`

      When this activity occurred.

      format: date-time

    - `organization_id: optional string or null`

      Organization ID this activity is associated with

    - `organization_uuid: optional string or null`

      Organization UUID where the activity occurred. Null when the activity is not tied to an organization (for example, login and logout events or calls to the Compliance API).

  - `ClaudeInsightsReportAttributionViewed object`

    A Smart Report was viewed or downloaded with its usage findings attributed to individual, identified members of the organization (rather than in the default rendering, which identifies no member), one session it lists was inspected from that attributed rendering, or an organization admin was shown which members one of its recommendations suggests.

    - `type: optional "claude_insights_report_attribution_viewed"`

      default: claude_insights_report_attribution_viewed

    - `actor: APIActor or UserActor or UnauthenticatedUserActor or 9 more`

      - `APIActor object`

        - `type: optional "api_actor"`

          default: api_actor

        - `api_key_id: string`

        - `ip_address: string`

        - `user_agent: string`

      - `UserActor object`

        - `type: optional "user_actor"`

          default: user_actor

        - `email_address: string`

          format: email

        - `ip_address: string`

        - `user_agent: string`

        - `user_id: string`

      - `UnauthenticatedUserActor object`

        - `type: optional "unauthenticated_user_actor"`

          default: unauthenticated_user_actor

        - `ip_address: string`

        - `user_agent: string`

        - `unauthenticated_email_address: optional string or null`

          format: email

      - `AnthropicActor object`

        - `type: optional "anthropic_actor"`

          default: anthropic_actor

        - `email_address: optional string or null`

          format: email

      - `SystemActor object`

        Automated background processing performed by Anthropic systems, acting
        without a user or customer credential.

        - `type: optional "system_actor"`

          default: system_actor

        - `service: optional string or null`

          Name of the automated process that performed the action, when known.

      - `AgentActor object`

        An agent acting under its own identity rather than a user's.

        - `type: optional "agent_actor"`

          default: agent_actor

        - `agent_id: string`

          The agent's ID, such as "cagt_01HX...".

      - `AdminAPIKeyActor object`

        - `type: optional "admin_api_key_actor"`

          default: admin_api_key_actor

        - `admin_api_key_id: string`

        - `ip_address: string`

        - `user_agent: string`

      - `ServiceAccountActor object`

        - `type: optional "service_account_actor"`

          default: service_account_actor

        - `ip_address: string`

        - `service_account_id: string`

        - `user_agent: string`

      - `ScimDirectorySyncActor object`

        - `type: optional "scim_directory_sync_actor"`

          default: scim_directory_sync_actor

        - `directory_id: string`

        - `workos_event_id: string`

        - `idp_connection_type: optional string or null`

      - `FederatedIdentityActor object`

        A federated external workload authenticated via a verified OIDC token.

        Carries the verified issuer, subject, and audience claims from the
        presented JWT.

        - `type: optional "federated_identity_actor"`

          default: federated_identity_actor

        - `issuer: string`

        - `subject: string`

        - `audience: optional array of string`

        - `ip_address: optional string or null`

        - `user_agent: optional string or null`

      - `FederatedActor object`

        An external identity asserted by a trusted provider — a cloud-provider
        gateway or a customer-registered federation issuer — acting without an
        Anthropic-provisioned account or service account.

        - `type: optional "federated_actor"`

          default: federated_actor

        - `provider: Aws or Azure or Gcp or Oidc`

          - `Aws object`

            Asserting party: the AWS account the organization is bound to.

            - `type: optional "aws"`

              default: aws

            - `account_id: string`

            - `signed_principal: string`

              The AWS-signed ARN of the IAM principal that requested the token.

          - `Azure object`

            Asserting party: the Azure subscription the organization is bound to.

            - `type: optional "azure"`

              default: azure

            - `subscription_id: string`

          - `Gcp object`

            Asserting party: the GCP project the organization is bound to.

            - `type: optional "gcp"`

              default: gcp

            - `project_number: string`

          - `Oidc object`

            Asserting party: a customer-registered OIDC federation issuer.

            - `type: optional "oidc"`

              default: oidc

            - `issuer: optional string or null`

              The federation issuer's URL. Null when the presented credential failed verification.

        - `ip_address: optional string or null`

        - `subject: optional string or null`

          The provider's verified identifier for the caller; its form depends on the provider.

        - `user_agent: optional string or null`

      - `AttestedDeviceActor object`

        An attested mobile device authenticated via Apple App Attest.

        - `type: optional "attested_device_actor"`

          default: attested_device_actor

        - `external_client_id: string`

        - `kid_hash: string`

        - `ip_address: optional string or null`

        - `user_agent: optional string or null`

    - `report_id: string`

      The report that was viewed with attribution, e.g. "insr_01HX...".

    - `id: optional string`

      Unique identifier for the activity e.g. 'activity_abcd1234'

    - `admission_arm: optional "admin" or "delegate" or "share_recipient" or "unspecified" or null`

      How the member who viewed the attributed rendering was admitted: an organization admin, a delegate (a member allowed to run reports on a limited scope), or a member the report was shared with. Not set on events recorded before this field existed.

      - `"admin"`

      - `"delegate"`

      - `"share_recipient"`

      - `"unspecified"`

    - `created_at: optional string`

      When this activity occurred.

      format: date-time

    - `organization_id: optional string or null`

      Organization ID this activity is associated with

    - `organization_uuid: optional string or null`

      Organization UUID where the activity occurred. Null when the activity is not tied to an organization (for example, login and logout events or calls to the Compliance API).

  - `ClaudeInsightsReportDeleted object`

    An archived Smart Report was permanently deleted, by an organization admin or by the delegate who ran it (a member the organization allowed to run reports on a limited scope): its document was removed; purge_confirmed says whether it was also removed from the organization's report list.

    - `type: optional "claude_insights_report_deleted"`

      default: claude_insights_report_deleted

    - `actor: APIActor or UserActor or UnauthenticatedUserActor or 9 more`

      - `APIActor object`

        - `type: optional "api_actor"`

          default: api_actor

        - `api_key_id: string`

        - `ip_address: string`

        - `user_agent: string`

      - `UserActor object`

        - `type: optional "user_actor"`

          default: user_actor

        - `email_address: string`

          format: email

        - `ip_address: string`

        - `user_agent: string`

        - `user_id: string`

      - `UnauthenticatedUserActor object`

        - `type: optional "unauthenticated_user_actor"`

          default: unauthenticated_user_actor

        - `ip_address: string`

        - `user_agent: string`

        - `unauthenticated_email_address: optional string or null`

          format: email

      - `AnthropicActor object`

        - `type: optional "anthropic_actor"`

          default: anthropic_actor

        - `email_address: optional string or null`

          format: email

      - `SystemActor object`

        Automated background processing performed by Anthropic systems, acting
        without a user or customer credential.

        - `type: optional "system_actor"`

          default: system_actor

        - `service: optional string or null`

          Name of the automated process that performed the action, when known.

      - `AgentActor object`

        An agent acting under its own identity rather than a user's.

        - `type: optional "agent_actor"`

          default: agent_actor

        - `agent_id: string`

          The agent's ID, such as "cagt_01HX...".

      - `AdminAPIKeyActor object`

        - `type: optional "admin_api_key_actor"`

          default: admin_api_key_actor

        - `admin_api_key_id: string`

        - `ip_address: string`

        - `user_agent: string`

      - `ServiceAccountActor object`

        - `type: optional "service_account_actor"`

          default: service_account_actor

        - `ip_address: string`

        - `service_account_id: string`

        - `user_agent: string`

      - `ScimDirectorySyncActor object`

        - `type: optional "scim_directory_sync_actor"`

          default: scim_directory_sync_actor

        - `directory_id: string`

        - `workos_event_id: string`

        - `idp_connection_type: optional string or null`

      - `FederatedIdentityActor object`

        A federated external workload authenticated via a verified OIDC token.

        Carries the verified issuer, subject, and audience claims from the
        presented JWT.

        - `type: optional "federated_identity_actor"`

          default: federated_identity_actor

        - `issuer: string`

        - `subject: string`

        - `audience: optional array of string`

        - `ip_address: optional string or null`

        - `user_agent: optional string or null`

      - `FederatedActor object`

        An external identity asserted by a trusted provider — a cloud-provider
        gateway or a customer-registered federation issuer — acting without an
        Anthropic-provisioned account or service account.

        - `type: optional "federated_actor"`

          default: federated_actor

        - `provider: Aws or Azure or Gcp or Oidc`

          - `Aws object`

            Asserting party: the AWS account the organization is bound to.

            - `type: optional "aws"`

              default: aws

            - `account_id: string`

            - `signed_principal: string`

              The AWS-signed ARN of the IAM principal that requested the token.

          - `Azure object`

            Asserting party: the Azure subscription the organization is bound to.

            - `type: optional "azure"`

              default: azure

            - `subscription_id: string`

          - `Gcp object`

            Asserting party: the GCP project the organization is bound to.

            - `type: optional "gcp"`

              default: gcp

            - `project_number: string`

          - `Oidc object`

            Asserting party: a customer-registered OIDC federation issuer.

            - `type: optional "oidc"`

              default: oidc

            - `issuer: optional string or null`

              The federation issuer's URL. Null when the presented credential failed verification.

        - `ip_address: optional string or null`

        - `subject: optional string or null`

          The provider's verified identifier for the caller; its form depends on the provider.

        - `user_agent: optional string or null`

      - `AttestedDeviceActor object`

        An attested mobile device authenticated via Apple App Attest.

        - `type: optional "attested_device_actor"`

          default: attested_device_actor

        - `external_client_id: string`

        - `kid_hash: string`

        - `ip_address: optional string or null`

        - `user_agent: optional string or null`

    - `report_id: string`

      The report that was deleted, e.g. "insr_01HX...".

    - `id: optional string`

      Unique identifier for the activity e.g. 'activity_abcd1234'

    - `created_at: optional string`

      When this activity occurred.

      format: date-time

    - `organization_id: optional string or null`

      Organization ID this activity is associated with

    - `organization_uuid: optional string or null`

      Organization UUID where the activity occurred. Null when the activity is not tied to an organization (for example, login and logout events or calls to the Compliance API).

    - `purge_confirmed: optional boolean or null`

      Whether the report was also removed from the organization's report list. False means the report document was removed but the report was not removed from the list (for example it was unarchived at the same time), so it may still appear there until a later delete succeeds. Not set on events recorded before this field existed.

  - `ClaudeInsightsReportFeedbackSubmitted object`

    Feedback was submitted on a Smart Report by an organization admin, by the delegate who ran it (a member the organization allowed to run reports on a limited scope), or by a member it was shared with. The event records which report was rated, not the ratings themselves or the member's written comment.

    - `type: optional "claude_insights_report_feedback_submitted"`

      default: claude_insights_report_feedback_submitted

    - `actor: APIActor or UserActor or UnauthenticatedUserActor or 9 more`

      - `APIActor object`

        - `type: optional "api_actor"`

          default: api_actor

        - `api_key_id: string`

        - `ip_address: string`

        - `user_agent: string`

      - `UserActor object`

        - `type: optional "user_actor"`

          default: user_actor

        - `email_address: string`

          format: email

        - `ip_address: string`

        - `user_agent: string`

        - `user_id: string`

      - `UnauthenticatedUserActor object`

        - `type: optional "unauthenticated_user_actor"`

          default: unauthenticated_user_actor

        - `ip_address: string`

        - `user_agent: string`

        - `unauthenticated_email_address: optional string or null`

          format: email

      - `AnthropicActor object`

        - `type: optional "anthropic_actor"`

          default: anthropic_actor

        - `email_address: optional string or null`

          format: email

      - `SystemActor object`

        Automated background processing performed by Anthropic systems, acting
        without a user or customer credential.

        - `type: optional "system_actor"`

          default: system_actor

        - `service: optional string or null`

          Name of the automated process that performed the action, when known.

      - `AgentActor object`

        An agent acting under its own identity rather than a user's.

        - `type: optional "agent_actor"`

          default: agent_actor

        - `agent_id: string`

          The agent's ID, such as "cagt_01HX...".

      - `AdminAPIKeyActor object`

        - `type: optional "admin_api_key_actor"`

          default: admin_api_key_actor

        - `admin_api_key_id: string`

        - `ip_address: string`

        - `user_agent: string`

      - `ServiceAccountActor object`

        - `type: optional "service_account_actor"`

          default: service_account_actor

        - `ip_address: string`

        - `service_account_id: string`

        - `user_agent: string`

      - `ScimDirectorySyncActor object`

        - `type: optional "scim_directory_sync_actor"`

          default: scim_directory_sync_actor

        - `directory_id: string`

        - `workos_event_id: string`

        - `idp_connection_type: optional string or null`

      - `FederatedIdentityActor object`

        A federated external workload authenticated via a verified OIDC token.

        Carries the verified issuer, subject, and audience claims from the
        presented JWT.

        - `type: optional "federated_identity_actor"`

          default: federated_identity_actor

        - `issuer: string`

        - `subject: string`

        - `audience: optional array of string`

        - `ip_address: optional string or null`

        - `user_agent: optional string or null`

      - `FederatedActor object`

        An external identity asserted by a trusted provider — a cloud-provider
        gateway or a customer-registered federation issuer — acting without an
        Anthropic-provisioned account or service account.

        - `type: optional "federated_actor"`

          default: federated_actor

        - `provider: Aws or Azure or Gcp or Oidc`

          - `Aws object`

            Asserting party: the AWS account the organization is bound to.

            - `type: optional "aws"`

              default: aws

            - `account_id: string`

            - `signed_principal: string`

              The AWS-signed ARN of the IAM principal that requested the token.

          - `Azure object`

            Asserting party: the Azure subscription the organization is bound to.

            - `type: optional "azure"`

              default: azure

            - `subscription_id: string`

          - `Gcp object`

            Asserting party: the GCP project the organization is bound to.

            - `type: optional "gcp"`

              default: gcp

            - `project_number: string`

          - `Oidc object`

            Asserting party: a customer-registered OIDC federation issuer.

            - `type: optional "oidc"`

              default: oidc

            - `issuer: optional string or null`

              The federation issuer's URL. Null when the presented credential failed verification.

        - `ip_address: optional string or null`

        - `subject: optional string or null`

          The provider's verified identifier for the caller; its form depends on the provider.

        - `user_agent: optional string or null`

      - `AttestedDeviceActor object`

        An attested mobile device authenticated via Apple App Attest.

        - `type: optional "attested_device_actor"`

          default: attested_device_actor

        - `external_client_id: string`

        - `kid_hash: string`

        - `ip_address: optional string or null`

        - `user_agent: optional string or null`

    - `report_id: string`

      The report the feedback was submitted on, e.g. "insr_01HX...".

    - `id: optional string`

      Unique identifier for the activity e.g. 'activity_abcd1234'

    - `created_at: optional string`

      When this activity occurred.

      format: date-time

    - `organization_id: optional string or null`

      Organization ID this activity is associated with

    - `organization_uuid: optional string or null`

      Organization UUID where the activity occurred. Null when the activity is not tied to an organization (for example, login and logout events or calls to the Compliance API).

  - `ClaudeInsightsReportRenamed object`

    A Smart Report was renamed, by an organization admin or by the delegate who ran it (a member the organization allowed to run reports on a limited scope).

    - `type: optional "claude_insights_report_renamed"`

      default: claude_insights_report_renamed

    - `actor: APIActor or UserActor or UnauthenticatedUserActor or 9 more`

      - `APIActor object`

        - `type: optional "api_actor"`

          default: api_actor

        - `api_key_id: string`

        - `ip_address: string`

        - `user_agent: string`

      - `UserActor object`

        - `type: optional "user_actor"`

          default: user_actor

        - `email_address: string`

          format: email

        - `ip_address: string`

        - `user_agent: string`

        - `user_id: string`

      - `UnauthenticatedUserActor object`

        - `type: optional "unauthenticated_user_actor"`

          default: unauthenticated_user_actor

        - `ip_address: string`

        - `user_agent: string`

        - `unauthenticated_email_address: optional string or null`

          format: email

      - `AnthropicActor object`

        - `type: optional "anthropic_actor"`

          default: anthropic_actor

        - `email_address: optional string or null`

          format: email

      - `SystemActor object`

        Automated background processing performed by Anthropic systems, acting
        without a user or customer credential.

        - `type: optional "system_actor"`

          default: system_actor

        - `service: optional string or null`

          Name of the automated process that performed the action, when known.

      - `AgentActor object`

        An agent acting under its own identity rather than a user's.

        - `type: optional "agent_actor"`

          default: agent_actor

        - `agent_id: string`

          The agent's ID, such as "cagt_01HX...".

      - `AdminAPIKeyActor object`

        - `type: optional "admin_api_key_actor"`

          default: admin_api_key_actor

        - `admin_api_key_id: string`

        - `ip_address: string`

        - `user_agent: string`

      - `ServiceAccountActor object`

        - `type: optional "service_account_actor"`

          default: service_account_actor

        - `ip_address: string`

        - `service_account_id: string`

        - `user_agent: string`

      - `ScimDirectorySyncActor object`

        - `type: optional "scim_directory_sync_actor"`

          default: scim_directory_sync_actor

        - `directory_id: string`

        - `workos_event_id: string`

        - `idp_connection_type: optional string or null`

      - `FederatedIdentityActor object`

        A federated external workload authenticated via a verified OIDC token.

        Carries the verified issuer, subject, and audience claims from the
        presented JWT.

        - `type: optional "federated_identity_actor"`

          default: federated_identity_actor

        - `issuer: string`

        - `subject: string`

        - `audience: optional array of string`

        - `ip_address: optional string or null`

        - `user_agent: optional string or null`

      - `FederatedActor object`

        An external identity asserted by a trusted provider — a cloud-provider
        gateway or a customer-registered federation issuer — acting without an
        Anthropic-provisioned account or service account.

        - `type: optional "federated_actor"`

          default: federated_actor

        - `provider: Aws or Azure or Gcp or Oidc`

          - `Aws object`

            Asserting party: the AWS account the organization is bound to.

            - `type: optional "aws"`

              default: aws

            - `account_id: string`

            - `signed_principal: string`

              The AWS-signed ARN of the IAM principal that requested the token.

          - `Azure object`

            Asserting party: the Azure subscription the organization is bound to.

            - `type: optional "azure"`

              default: azure

            - `subscription_id: string`

          - `Gcp object`

            Asserting party: the GCP project the organization is bound to.

            - `type: optional "gcp"`

              default: gcp

            - `project_number: string`

          - `Oidc object`

            Asserting party: a customer-registered OIDC federation issuer.

            - `type: optional "oidc"`

              default: oidc

            - `issuer: optional string or null`

              The federation issuer's URL. Null when the presented credential failed verification.

        - `ip_address: optional string or null`

        - `subject: optional string or null`

          The provider's verified identifier for the caller; its form depends on the provider.

        - `user_agent: optional string or null`

      - `AttestedDeviceActor object`

        An attested mobile device authenticated via Apple App Attest.

        - `type: optional "attested_device_actor"`

          default: attested_device_actor

        - `external_client_id: string`

        - `kid_hash: string`

        - `ip_address: optional string or null`

        - `user_agent: optional string or null`

    - `report_id: string`

      The report that was renamed, e.g. "insr_01HX...".

    - `id: optional string`

      Unique identifier for the activity e.g. 'activity_abcd1234'

    - `created_at: optional string`

      When this activity occurred.

      format: date-time

    - `organization_id: optional string or null`

      Organization ID this activity is associated with

    - `organization_uuid: optional string or null`

      Organization UUID where the activity occurred. Null when the activity is not tied to an organization (for example, login and logout events or calls to the Compliance API).

  - `ClaudeInsightsReportSharingUpdated object`

    An organization admin, or the delegate who ran the report (a member the organization allowed to run reports on a limited scope), changed who a Smart Report is shared with: the organization members who may open the report by link, and whether they may open the rendering that attributes findings to individual members.

    - `type: optional "claude_insights_report_sharing_updated"`

      default: claude_insights_report_sharing_updated

    - `actor: APIActor or UserActor or UnauthenticatedUserActor or 9 more`

      - `APIActor object`

        - `type: optional "api_actor"`

          default: api_actor

        - `api_key_id: string`

        - `ip_address: string`

        - `user_agent: string`

      - `UserActor object`

        - `type: optional "user_actor"`

          default: user_actor

        - `email_address: string`

          format: email

        - `ip_address: string`

        - `user_agent: string`

        - `user_id: string`

      - `UnauthenticatedUserActor object`

        - `type: optional "unauthenticated_user_actor"`

          default: unauthenticated_user_actor

        - `ip_address: string`

        - `user_agent: string`

        - `unauthenticated_email_address: optional string or null`

          format: email

      - `AnthropicActor object`

        - `type: optional "anthropic_actor"`

          default: anthropic_actor

        - `email_address: optional string or null`

          format: email

      - `SystemActor object`

        Automated background processing performed by Anthropic systems, acting
        without a user or customer credential.

        - `type: optional "system_actor"`

          default: system_actor

        - `service: optional string or null`

          Name of the automated process that performed the action, when known.

      - `AgentActor object`

        An agent acting under its own identity rather than a user's.

        - `type: optional "agent_actor"`

          default: agent_actor

        - `agent_id: string`

          The agent's ID, such as "cagt_01HX...".

      - `AdminAPIKeyActor object`

        - `type: optional "admin_api_key_actor"`

          default: admin_api_key_actor

        - `admin_api_key_id: string`

        - `ip_address: string`

        - `user_agent: string`

      - `ServiceAccountActor object`

        - `type: optional "service_account_actor"`

          default: service_account_actor

        - `ip_address: string`

        - `service_account_id: string`

        - `user_agent: string`

      - `ScimDirectorySyncActor object`

        - `type: optional "scim_directory_sync_actor"`

          default: scim_directory_sync_actor

        - `directory_id: string`

        - `workos_event_id: string`

        - `idp_connection_type: optional string or null`

      - `FederatedIdentityActor object`

        A federated external workload authenticated via a verified OIDC token.

        Carries the verified issuer, subject, and audience claims from the
        presented JWT.

        - `type: optional "federated_identity_actor"`

          default: federated_identity_actor

        - `issuer: string`

        - `subject: string`

        - `audience: optional array of string`

        - `ip_address: optional string or null`

        - `user_agent: optional string or null`

      - `FederatedActor object`

        An external identity asserted by a trusted provider — a cloud-provider
        gateway or a customer-registered federation issuer — acting without an
        Anthropic-provisioned account or service account.

        - `type: optional "federated_actor"`

          default: federated_actor

        - `provider: Aws or Azure or Gcp or Oidc`

          - `Aws object`

            Asserting party: the AWS account the organization is bound to.

            - `type: optional "aws"`

              default: aws

            - `account_id: string`

            - `signed_principal: string`

              The AWS-signed ARN of the IAM principal that requested the token.

          - `Azure object`

            Asserting party: the Azure subscription the organization is bound to.

            - `type: optional "azure"`

              default: azure

            - `subscription_id: string`

          - `Gcp object`

            Asserting party: the GCP project the organization is bound to.

            - `type: optional "gcp"`

              default: gcp

            - `project_number: string`

          - `Oidc object`

            Asserting party: a customer-registered OIDC federation issuer.

            - `type: optional "oidc"`

              default: oidc

            - `issuer: optional string or null`

              The federation issuer's URL. Null when the presented credential failed verification.

        - `ip_address: optional string or null`

        - `subject: optional string or null`

          The provider's verified identifier for the caller; its form depends on the provider.

        - `user_agent: optional string or null`

      - `AttestedDeviceActor object`

        An attested mobile device authenticated via Apple App Attest.

        - `type: optional "attested_device_actor"`

          default: attested_device_actor

        - `external_client_id: string`

        - `kid_hash: string`

        - `ip_address: optional string or null`

        - `user_agent: optional string or null`

    - `attributed_view_allowed: boolean`

      Whether, after the change, the members the report is shared with may open the rendering that attributes findings to individual members.

    - `report_id: string`

      The report whose sharing was changed, e.g. "insr_01HX...".

    - `id: optional string`

      Unique identifier for the activity e.g. 'activity_abcd1234'

    - `added_account_ids: optional array of string`

      The members granted access by this change, e.g. "user_01HX...".

    - `created_at: optional string`

      When this activity occurred.

      format: date-time

    - `organization_id: optional string or null`

      Organization ID this activity is associated with

    - `organization_uuid: optional string or null`

      Organization UUID where the activity occurred. Null when the activity is not tied to an organization (for example, login and logout events or calls to the Compliance API).

    - `removed_account_ids: optional array of string`

      The members whose access was removed by this change, e.g. "user_01HX...".

  - `ClaudeInsightsReportTemplateCreated object`

    An organization admin saved a new Smart Reports template that reports can be started from.

    - `type: optional "claude_insights_report_template_created"`

      default: claude_insights_report_template_created

    - `actor: APIActor or UserActor or UnauthenticatedUserActor or 9 more`

      - `APIActor object`

        - `type: optional "api_actor"`

          default: api_actor

        - `api_key_id: string`

        - `ip_address: string`

        - `user_agent: string`

      - `UserActor object`

        - `type: optional "user_actor"`

          default: user_actor

        - `email_address: string`

          format: email

        - `ip_address: string`

        - `user_agent: string`

        - `user_id: string`

      - `UnauthenticatedUserActor object`

        - `type: optional "unauthenticated_user_actor"`

          default: unauthenticated_user_actor

        - `ip_address: string`

        - `user_agent: string`

        - `unauthenticated_email_address: optional string or null`

          format: email

      - `AnthropicActor object`

        - `type: optional "anthropic_actor"`

          default: anthropic_actor

        - `email_address: optional string or null`

          format: email

      - `SystemActor object`

        Automated background processing performed by Anthropic systems, acting
        without a user or customer credential.

        - `type: optional "system_actor"`

          default: system_actor

        - `service: optional string or null`

          Name of the automated process that performed the action, when known.

      - `AgentActor object`

        An agent acting under its own identity rather than a user's.

        - `type: optional "agent_actor"`

          default: agent_actor

        - `agent_id: string`

          The agent's ID, such as "cagt_01HX...".

      - `AdminAPIKeyActor object`

        - `type: optional "admin_api_key_actor"`

          default: admin_api_key_actor

        - `admin_api_key_id: string`

        - `ip_address: string`

        - `user_agent: string`

      - `ServiceAccountActor object`

        - `type: optional "service_account_actor"`

          default: service_account_actor

        - `ip_address: string`

        - `service_account_id: string`

        - `user_agent: string`

      - `ScimDirectorySyncActor object`

        - `type: optional "scim_directory_sync_actor"`

          default: scim_directory_sync_actor

        - `directory_id: string`

        - `workos_event_id: string`

        - `idp_connection_type: optional string or null`

      - `FederatedIdentityActor object`

        A federated external workload authenticated via a verified OIDC token.

        Carries the verified issuer, subject, and audience claims from the
        presented JWT.

        - `type: optional "federated_identity_actor"`

          default: federated_identity_actor

        - `issuer: string`

        - `subject: string`

        - `audience: optional array of string`

        - `ip_address: optional string or null`

        - `user_agent: optional string or null`

      - `FederatedActor object`

        An external identity asserted by a trusted provider — a cloud-provider
        gateway or a customer-registered federation issuer — acting without an
        Anthropic-provisioned account or service account.

        - `type: optional "federated_actor"`

          default: federated_actor

        - `provider: Aws or Azure or Gcp or Oidc`

          - `Aws object`

            Asserting party: the AWS account the organization is bound to.

            - `type: optional "aws"`

              default: aws

            - `account_id: string`

            - `signed_principal: string`

              The AWS-signed ARN of the IAM principal that requested the token.

          - `Azure object`

            Asserting party: the Azure subscription the organization is bound to.

            - `type: optional "azure"`

              default: azure

            - `subscription_id: string`

          - `Gcp object`

            Asserting party: the GCP project the organization is bound to.

            - `type: optional "gcp"`

              default: gcp

            - `project_number: string`

          - `Oidc object`

            Asserting party: a customer-registered OIDC federation issuer.

            - `type: optional "oidc"`

              default: oidc

            - `issuer: optional string or null`

              The federation issuer's URL. Null when the presented credential failed verification.

        - `ip_address: optional string or null`

        - `subject: optional string or null`

          The provider's verified identifier for the caller; its form depends on the provider.

        - `user_agent: optional string or null`

      - `AttestedDeviceActor object`

        An attested mobile device authenticated via Apple App Attest.

        - `type: optional "attested_device_actor"`

          default: attested_device_actor

        - `external_client_id: string`

        - `kid_hash: string`

        - `ip_address: optional string or null`

        - `user_agent: optional string or null`

    - `template_id: string`

      The template that was created, e.g. "itpl_01HX...".

    - `id: optional string`

      Unique identifier for the activity e.g. 'activity_abcd1234'

    - `created_at: optional string`

      When this activity occurred.

      format: date-time

    - `organization_id: optional string or null`

      Organization ID this activity is associated with

    - `organization_uuid: optional string or null`

      Organization UUID where the activity occurred. Null when the activity is not tied to an organization (for example, login and logout events or calls to the Compliance API).

  - `ClaudeInsightsReportTemplateDeleted object`

    An organization admin permanently deleted one of the organization's Smart Reports templates; reports already started from it are kept.

    - `type: optional "claude_insights_report_template_deleted"`

      default: claude_insights_report_template_deleted

    - `actor: APIActor or UserActor or UnauthenticatedUserActor or 9 more`

      - `APIActor object`

        - `type: optional "api_actor"`

          default: api_actor

        - `api_key_id: string`

        - `ip_address: string`

        - `user_agent: string`

      - `UserActor object`

        - `type: optional "user_actor"`

          default: user_actor

        - `email_address: string`

          format: email

        - `ip_address: string`

        - `user_agent: string`

        - `user_id: string`

      - `UnauthenticatedUserActor object`

        - `type: optional "unauthenticated_user_actor"`

          default: unauthenticated_user_actor

        - `ip_address: string`

        - `user_agent: string`

        - `unauthenticated_email_address: optional string or null`

          format: email

      - `AnthropicActor object`

        - `type: optional "anthropic_actor"`

          default: anthropic_actor

        - `email_address: optional string or null`

          format: email

      - `SystemActor object`

        Automated background processing performed by Anthropic systems, acting
        without a user or customer credential.

        - `type: optional "system_actor"`

          default: system_actor

        - `service: optional string or null`

          Name of the automated process that performed the action, when known.

      - `AgentActor object`

        An agent acting under its own identity rather than a user's.

        - `type: optional "agent_actor"`

          default: agent_actor

        - `agent_id: string`

          The agent's ID, such as "cagt_01HX...".

      - `AdminAPIKeyActor object`

        - `type: optional "admin_api_key_actor"`

          default: admin_api_key_actor

        - `admin_api_key_id: string`

        - `ip_address: string`

        - `user_agent: string`

      - `ServiceAccountActor object`

        - `type: optional "service_account_actor"`

          default: service_account_actor

        - `ip_address: string`

        - `service_account_id: string`

        - `user_agent: string`

      - `ScimDirectorySyncActor object`

        - `type: optional "scim_directory_sync_actor"`

          default: scim_directory_sync_actor

        - `directory_id: string`

        - `workos_event_id: string`

        - `idp_connection_type: optional string or null`

      - `FederatedIdentityActor object`

        A federated external workload authenticated via a verified OIDC token.

        Carries the verified issuer, subject, and audience claims from the
        presented JWT.

        - `type: optional "federated_identity_actor"`

          default: federated_identity_actor

        - `issuer: string`

        - `subject: string`

        - `audience: optional array of string`

        - `ip_address: optional string or null`

        - `user_agent: optional string or null`

      - `FederatedActor object`

        An external identity asserted by a trusted provider — a cloud-provider
        gateway or a customer-registered federation issuer — acting without an
        Anthropic-provisioned account or service account.

        - `type: optional "federated_actor"`

          default: federated_actor

        - `provider: Aws or Azure or Gcp or Oidc`

          - `Aws object`

            Asserting party: the AWS account the organization is bound to.

            - `type: optional "aws"`

              default: aws

            - `account_id: string`

            - `signed_principal: string`

              The AWS-signed ARN of the IAM principal that requested the token.

          - `Azure object`

            Asserting party: the Azure subscription the organization is bound to.

            - `type: optional "azure"`

              default: azure

            - `subscription_id: string`

          - `Gcp object`

            Asserting party: the GCP project the organization is bound to.

            - `type: optional "gcp"`

              default: gcp

            - `project_number: string`

          - `Oidc object`

            Asserting party: a customer-registered OIDC federation issuer.

            - `type: optional "oidc"`

              default: oidc

            - `issuer: optional string or null`

              The federation issuer's URL. Null when the presented credential failed verification.

        - `ip_address: optional string or null`

        - `subject: optional string or null`

          The provider's verified identifier for the caller; its form depends on the provider.

        - `user_agent: optional string or null`

      - `AttestedDeviceActor object`

        An attested mobile device authenticated via Apple App Attest.

        - `type: optional "attested_device_actor"`

          default: attested_device_actor

        - `external_client_id: string`

        - `kid_hash: string`

        - `ip_address: optional string or null`

        - `user_agent: optional string or null`

    - `template_id: string`

      The template that was deleted, e.g. "itpl_01HX...".

    - `id: optional string`

      Unique identifier for the activity e.g. 'activity_abcd1234'

    - `created_at: optional string`

      When this activity occurred.

      format: date-time

    - `organization_id: optional string or null`

      Organization ID this activity is associated with

    - `organization_uuid: optional string or null`

      Organization UUID where the activity occurred. Null when the activity is not tied to an organization (for example, login and logout events or calls to the Compliance API).

  - `ClaudeInsightsReportTemplateUpdated object`

    An organization admin saved changes to one of the organization's Smart Reports templates.

    - `type: optional "claude_insights_report_template_updated"`

      default: claude_insights_report_template_updated

    - `actor: APIActor or UserActor or UnauthenticatedUserActor or 9 more`

      - `APIActor object`

        - `type: optional "api_actor"`

          default: api_actor

        - `api_key_id: string`

        - `ip_address: string`

        - `user_agent: string`

      - `UserActor object`

        - `type: optional "user_actor"`

          default: user_actor

        - `email_address: string`

          format: email

        - `ip_address: string`

        - `user_agent: string`

        - `user_id: string`

      - `UnauthenticatedUserActor object`

        - `type: optional "unauthenticated_user_actor"`

          default: unauthenticated_user_actor

        - `ip_address: string`

        - `user_agent: string`

        - `unauthenticated_email_address: optional string or null`

          format: email

      - `AnthropicActor object`

        - `type: optional "anthropic_actor"`

          default: anthropic_actor

        - `email_address: optional string or null`

          format: email

      - `SystemActor object`

        Automated background processing performed by Anthropic systems, acting
        without a user or customer credential.

        - `type: optional "system_actor"`

          default: system_actor

        - `service: optional string or null`

          Name of the automated process that performed the action, when known.

      - `AgentActor object`

        An agent acting under its own identity rather than a user's.

        - `type: optional "agent_actor"`

          default: agent_actor

        - `agent_id: string`

          The agent's ID, such as "cagt_01HX...".

      - `AdminAPIKeyActor object`

        - `type: optional "admin_api_key_actor"`

          default: admin_api_key_actor

        - `admin_api_key_id: string`

        - `ip_address: string`

        - `user_agent: string`

      - `ServiceAccountActor object`

        - `type: optional "service_account_actor"`

          default: service_account_actor

        - `ip_address: string`

        - `service_account_id: string`

        - `user_agent: string`

      - `ScimDirectorySyncActor object`

        - `type: optional "scim_directory_sync_actor"`

          default: scim_directory_sync_actor

        - `directory_id: string`

        - `workos_event_id: string`

        - `idp_connection_type: optional string or null`

      - `FederatedIdentityActor object`

        A federated external workload authenticated via a verified OIDC token.

        Carries the verified issuer, subject, and audience claims from the
        presented JWT.

        - `type: optional "federated_identity_actor"`

          default: federated_identity_actor

        - `issuer: string`

        - `subject: string`

        - `audience: optional array of string`

        - `ip_address: optional string or null`

        - `user_agent: optional string or null`

      - `FederatedActor object`

        An external identity asserted by a trusted provider — a cloud-provider
        gateway or a customer-registered federation issuer — acting without an
        Anthropic-provisioned account or service account.

        - `type: optional "federated_actor"`

          default: federated_actor

        - `provider: Aws or Azure or Gcp or Oidc`

          - `Aws object`

            Asserting party: the AWS account the organization is bound to.

            - `type: optional "aws"`

              default: aws

            - `account_id: string`

            - `signed_principal: string`

              The AWS-signed ARN of the IAM principal that requested the token.

          - `Azure object`

            Asserting party: the Azure subscription the organization is bound to.

            - `type: optional "azure"`

              default: azure

            - `subscription_id: string`

          - `Gcp object`

            Asserting party: the GCP project the organization is bound to.

            - `type: optional "gcp"`

              default: gcp

            - `project_number: string`

          - `Oidc object`

            Asserting party: a customer-registered OIDC federation issuer.

            - `type: optional "oidc"`

              default: oidc

            - `issuer: optional string or null`

              The federation issuer's URL. Null when the presented credential failed verification.

        - `ip_address: optional string or null`

        - `subject: optional string or null`

          The provider's verified identifier for the caller; its form depends on the provider.

        - `user_agent: optional string or null`

      - `AttestedDeviceActor object`

        An attested mobile device authenticated via Apple App Attest.

        - `type: optional "attested_device_actor"`

          default: attested_device_actor

        - `external_client_id: string`

        - `kid_hash: string`

        - `ip_address: optional string or null`

        - `user_agent: optional string or null`

    - `template_id: string`

      The template that was changed, e.g. "itpl_01HX...".

    - `version: number`

      The template's version number after this save: its first save is version 1, and each later save adds one.

    - `id: optional string`

      Unique identifier for the activity e.g. 'activity_abcd1234'

    - `created_at: optional string`

      When this activity occurred.

      format: date-time

    - `organization_id: optional string or null`

      Organization ID this activity is associated with

    - `organization_uuid: optional string or null`

      Organization UUID where the activity occurred. Null when the activity is not tied to an organization (for example, login and logout events or calls to the Compliance API).

  - `ClaudeInsightsReportTriggered object`

    A Smart Report was triggered by an organization admin, or by a delegate: a member the organization allowed to run reports on a limited scope. A Smart Report is an aggregate analysis of the organization's usage over a date range, optionally scoped to one or more directory groups, to a directory attribute's values, or to product surfaces.

    - `type: optional "claude_insights_report_triggered"`

      default: claude_insights_report_triggered

    - `actor: APIActor or UserActor or UnauthenticatedUserActor or 9 more`

      - `APIActor object`

        - `type: optional "api_actor"`

          default: api_actor

        - `api_key_id: string`

        - `ip_address: string`

        - `user_agent: string`

      - `UserActor object`

        - `type: optional "user_actor"`

          default: user_actor

        - `email_address: string`

          format: email

        - `ip_address: string`

        - `user_agent: string`

        - `user_id: string`

      - `UnauthenticatedUserActor object`

        - `type: optional "unauthenticated_user_actor"`

          default: unauthenticated_user_actor

        - `ip_address: string`

        - `user_agent: string`

        - `unauthenticated_email_address: optional string or null`

          format: email

      - `AnthropicActor object`

        - `type: optional "anthropic_actor"`

          default: anthropic_actor

        - `email_address: optional string or null`

          format: email

      - `SystemActor object`

        Automated background processing performed by Anthropic systems, acting
        without a user or customer credential.

        - `type: optional "system_actor"`

          default: system_actor

        - `service: optional string or null`

          Name of the automated process that performed the action, when known.

      - `AgentActor object`

        An agent acting under its own identity rather than a user's.

        - `type: optional "agent_actor"`

          default: agent_actor

        - `agent_id: string`

          The agent's ID, such as "cagt_01HX...".

      - `AdminAPIKeyActor object`

        - `type: optional "admin_api_key_actor"`

          default: admin_api_key_actor

        - `admin_api_key_id: string`

        - `ip_address: string`

        - `user_agent: string`

      - `ServiceAccountActor object`

        - `type: optional "service_account_actor"`

          default: service_account_actor

        - `ip_address: string`

        - `service_account_id: string`

        - `user_agent: string`

      - `ScimDirectorySyncActor object`

        - `type: optional "scim_directory_sync_actor"`

          default: scim_directory_sync_actor

        - `directory_id: string`

        - `workos_event_id: string`

        - `idp_connection_type: optional string or null`

      - `FederatedIdentityActor object`

        A federated external workload authenticated via a verified OIDC token.

        Carries the verified issuer, subject, and audience claims from the
        presented JWT.

        - `type: optional "federated_identity_actor"`

          default: federated_identity_actor

        - `issuer: string`

        - `subject: string`

        - `audience: optional array of string`

        - `ip_address: optional string or null`

        - `user_agent: optional string or null`

      - `FederatedActor object`

        An external identity asserted by a trusted provider — a cloud-provider
        gateway or a customer-registered federation issuer — acting without an
        Anthropic-provisioned account or service account.

        - `type: optional "federated_actor"`

          default: federated_actor

        - `provider: Aws or Azure or Gcp or Oidc`

          - `Aws object`

            Asserting party: the AWS account the organization is bound to.

            - `type: optional "aws"`

              default: aws

            - `account_id: string`

            - `signed_principal: string`

              The AWS-signed ARN of the IAM principal that requested the token.

          - `Azure object`

            Asserting party: the Azure subscription the organization is bound to.

            - `type: optional "azure"`

              default: azure

            - `subscription_id: string`

          - `Gcp object`

            Asserting party: the GCP project the organization is bound to.

            - `type: optional "gcp"`

              default: gcp

            - `project_number: string`

          - `Oidc object`

            Asserting party: a customer-registered OIDC federation issuer.

            - `type: optional "oidc"`

              default: oidc

            - `issuer: optional string or null`

              The federation issuer's URL. Null when the presented credential failed verification.

        - `ip_address: optional string or null`

        - `subject: optional string or null`

          The provider's verified identifier for the caller; its form depends on the provider.

        - `user_agent: optional string or null`

      - `AttestedDeviceActor object`

        An attested mobile device authenticated via Apple App Attest.

        - `type: optional "attested_device_actor"`

          default: attested_device_actor

        - `external_client_id: string`

        - `kid_hash: string`

        - `ip_address: optional string or null`

        - `user_agent: optional string or null`

    - `report_id: string`

      The report that was triggered, e.g. "insr_01HX...".

    - `id: optional string`

      Unique identifier for the activity e.g. 'activity_abcd1234'

    - `admission_arm: optional "admin" or "delegate" or "unspecified" or null`

      How the member who triggered the report was admitted: an organization admin or a delegate. Not set on events recorded before this field existed.

      - `"admin"`

      - `"delegate"`

      - `"unspecified"`

    - `created_at: optional string`

      When this activity occurred.

      format: date-time

    - `end_date: optional string or null`

      Last day (ISO 8601 date) of the date range the report covers, when specified.

    - `organization_id: optional string or null`

      Organization ID this activity is associated with

    - `organization_uuid: optional string or null`

      Organization UUID where the activity occurred. Null when the activity is not tied to an organization (for example, login and logout events or calls to the Compliance API).

    - `products: optional array of string`

      Product surfaces the report was scoped to, for example "chat", "cc" (Claude Code) or "cowork". Empty when the report covers all products.

    - `requester_account_id: optional string or null`

      The member who triggered the report, e.g. "user_01HX...". Not set on events recorded before this field existed.

    - `resolved_population: optional number or null`

      How many accounts the directory listed under the selected groups or attribute values when the report was triggered. Not set for a report covering the whole organization, nor on events recorded before this field existed.

    - `scim_group_ids: optional array of string`

      Directory groups the report was scoped to. Empty when the report covers the whole organization.

    - `scope_attribute: optional string or null`

      Directory attribute ("department" / "cost_center") the report was scoped to. Unset when the report is not attribute-scoped.

    - `scope_attribute_values: optional array of string`

      The selected values of that attribute as the directory carries them (customer directory text). Empty when the report is not attribute-scoped.

    - `scope_kind: optional "attribute" or "groups" or "unspecified" or "whole_organization" or null`

      What the report's population was scoped to. Not set on events recorded before this field existed.

      - `"attribute"`

      - `"groups"`

      - `"unspecified"`

      - `"whole_organization"`

    - `start_date: optional string or null`

      First day (ISO 8601 date) of the date range the report covers, when specified.

  - `ClaudeInsightsReportUnarchived object`

    An archived Smart Report was restored to the organization's default report list, by an organization admin or by the delegate who ran it (a member the organization allowed to run reports on a limited scope).

    - `type: optional "claude_insights_report_unarchived"`

      default: claude_insights_report_unarchived

    - `actor: APIActor or UserActor or UnauthenticatedUserActor or 9 more`

      - `APIActor object`

        - `type: optional "api_actor"`

          default: api_actor

        - `api_key_id: string`

        - `ip_address: string`

        - `user_agent: string`

      - `UserActor object`

        - `type: optional "user_actor"`

          default: user_actor

        - `email_address: string`

          format: email

        - `ip_address: string`

        - `user_agent: string`

        - `user_id: string`

      - `UnauthenticatedUserActor object`

        - `type: optional "unauthenticated_user_actor"`

          default: unauthenticated_user_actor

        - `ip_address: string`

        - `user_agent: string`

        - `unauthenticated_email_address: optional string or null`

          format: email

      - `AnthropicActor object`

        - `type: optional "anthropic_actor"`

          default: anthropic_actor

        - `email_address: optional string or null`

          format: email

      - `SystemActor object`

        Automated background processing performed by Anthropic systems, acting
        without a user or customer credential.

        - `type: optional "system_actor"`

          default: system_actor

        - `service: optional string or null`

          Name of the automated process that performed the action, when known.

      - `AgentActor object`

        An agent acting under its own identity rather than a user's.

        - `type: optional "agent_actor"`

          default: agent_actor

        - `agent_id: string`

          The agent's ID, such as "cagt_01HX...".

      - `AdminAPIKeyActor object`

        - `type: optional "admin_api_key_actor"`

          default: admin_api_key_actor

        - `admin_api_key_id: string`

        - `ip_address: string`

        - `user_agent: string`

      - `ServiceAccountActor object`

        - `type: optional "service_account_actor"`

          default: service_account_actor

        - `ip_address: string`

        - `service_account_id: string`

        - `user_agent: string`

      - `ScimDirectorySyncActor object`

        - `type: optional "scim_directory_sync_actor"`

          default: scim_directory_sync_actor

        - `directory_id: string`

        - `workos_event_id: string`

        - `idp_connection_type: optional string or null`

      - `FederatedIdentityActor object`

        A federated external workload authenticated via a verified OIDC token.

        Carries the verified issuer, subject, and audience claims from the
        presented JWT.

        - `type: optional "federated_identity_actor"`

          default: federated_identity_actor

        - `issuer: string`

        - `subject: string`

        - `audience: optional array of string`

        - `ip_address: optional string or null`

        - `user_agent: optional string or null`

      - `FederatedActor object`

        An external identity asserted by a trusted provider — a cloud-provider
        gateway or a customer-registered federation issuer — acting without an
        Anthropic-provisioned account or service account.

        - `type: optional "federated_actor"`

          default: federated_actor

        - `provider: Aws or Azure or Gcp or Oidc`

          - `Aws object`

            Asserting party: the AWS account the organization is bound to.

            - `type: optional "aws"`

              default: aws

            - `account_id: string`

            - `signed_principal: string`

              The AWS-signed ARN of the IAM principal that requested the token.

          - `Azure object`

            Asserting party: the Azure subscription the organization is bound to.

            - `type: optional "azure"`

              default: azure

            - `subscription_id: string`

          - `Gcp object`

            Asserting party: the GCP project the organization is bound to.

            - `type: optional "gcp"`

              default: gcp

            - `project_number: string`

          - `Oidc object`

            Asserting party: a customer-registered OIDC federation issuer.

            - `type: optional "oidc"`

              default: oidc

            - `issuer: optional string or null`

              The federation issuer's URL. Null when the presented credential failed verification.

        - `ip_address: optional string or null`

        - `subject: optional string or null`

          The provider's verified identifier for the caller; its form depends on the provider.

        - `user_agent: optional string or null`

      - `AttestedDeviceActor object`

        An attested mobile device authenticated via Apple App Attest.

        - `type: optional "attested_device_actor"`

          default: attested_device_actor

        - `external_client_id: string`

        - `kid_hash: string`

        - `ip_address: optional string or null`

        - `user_agent: optional string or null`

    - `report_id: string`

      The report that was restored, e.g. "insr_01HX...".

    - `id: optional string`

      Unique identifier for the activity e.g. 'activity_abcd1234'

    - `created_at: optional string`

      When this activity occurred.

      format: date-time

    - `organization_id: optional string or null`

      Organization ID this activity is associated with

    - `organization_uuid: optional string or null`

      Organization UUID where the activity occurred. Null when the activity is not tied to an organization (for example, login and logout events or calls to the Compliance API).

  - `ClaudeInsightsReportViewed object`

    A Smart Report was viewed or downloaded in its default rendering, which identifies no member of the organization (viewing or downloading the rendering that attributes findings to individual members is recorded as a separate activity).

    - `type: optional "claude_insights_report_viewed"`

      default: claude_insights_report_viewed

    - `actor: APIActor or UserActor or UnauthenticatedUserActor or 9 more`

      - `APIActor object`

        - `type: optional "api_actor"`

          default: api_actor

        - `api_key_id: string`

        - `ip_address: string`

        - `user_agent: string`

      - `UserActor object`

        - `type: optional "user_actor"`

          default: user_actor

        - `email_address: string`

          format: email

        - `ip_address: string`

        - `user_agent: string`

        - `user_id: string`

      - `UnauthenticatedUserActor object`

        - `type: optional "unauthenticated_user_actor"`

          default: unauthenticated_user_actor

        - `ip_address: string`

        - `user_agent: string`

        - `unauthenticated_email_address: optional string or null`

          format: email

      - `AnthropicActor object`

        - `type: optional "anthropic_actor"`

          default: anthropic_actor

        - `email_address: optional string or null`

          format: email

      - `SystemActor object`

        Automated background processing performed by Anthropic systems, acting
        without a user or customer credential.

        - `type: optional "system_actor"`

          default: system_actor

        - `service: optional string or null`

          Name of the automated process that performed the action, when known.

      - `AgentActor object`

        An agent acting under its own identity rather than a user's.

        - `type: optional "agent_actor"`

          default: agent_actor

        - `agent_id: string`

          The agent's ID, such as "cagt_01HX...".

      - `AdminAPIKeyActor object`

        - `type: optional "admin_api_key_actor"`

          default: admin_api_key_actor

        - `admin_api_key_id: string`

        - `ip_address: string`

        - `user_agent: string`

      - `ServiceAccountActor object`

        - `type: optional "service_account_actor"`

          default: service_account_actor

        - `ip_address: string`

        - `service_account_id: string`

        - `user_agent: string`

      - `ScimDirectorySyncActor object`

        - `type: optional "scim_directory_sync_actor"`

          default: scim_directory_sync_actor

        - `directory_id: string`

        - `workos_event_id: string`

        - `idp_connection_type: optional string or null`

      - `FederatedIdentityActor object`

        A federated external workload authenticated via a verified OIDC token.

        Carries the verified issuer, subject, and audience claims from the
        presented JWT.

        - `type: optional "federated_identity_actor"`

          default: federated_identity_actor

        - `issuer: string`

        - `subject: string`

        - `audience: optional array of string`

        - `ip_address: optional string or null`

        - `user_agent: optional string or null`

      - `FederatedActor object`

        An external identity asserted by a trusted provider — a cloud-provider
        gateway or a customer-registered federation issuer — acting without an
        Anthropic-provisioned account or service account.

        - `type: optional "federated_actor"`

          default: federated_actor

        - `provider: Aws or Azure or Gcp or Oidc`

          - `Aws object`

            Asserting party: the AWS account the organization is bound to.

            - `type: optional "aws"`

              default: aws

            - `account_id: string`

            - `signed_principal: string`

              The AWS-signed ARN of the IAM principal that requested the token.

          - `Azure object`

            Asserting party: the Azure subscription the organization is bound to.

            - `type: optional "azure"`

              default: azure

            - `subscription_id: string`

          - `Gcp object`

            Asserting party: the GCP project the organization is bound to.

            - `type: optional "gcp"`

              default: gcp

            - `project_number: string`

          - `Oidc object`

            Asserting party: a customer-registered OIDC federation issuer.

            - `type: optional "oidc"`

              default: oidc

            - `issuer: optional string or null`

              The federation issuer's URL. Null when the presented credential failed verification.

        - `ip_address: optional string or null`

        - `subject: optional string or null`

          The provider's verified identifier for the caller; its form depends on the provider.

        - `user_agent: optional string or null`

      - `AttestedDeviceActor object`

        An attested mobile device authenticated via Apple App Attest.

        - `type: optional "attested_device_actor"`

          default: attested_device_actor

        - `external_client_id: string`

        - `kid_hash: string`

        - `ip_address: optional string or null`

        - `user_agent: optional string or null`

    - `report_id: string`

      The report that was viewed, e.g. "insr_01HX...".

    - `id: optional string`

      Unique identifier for the activity e.g. 'activity_abcd1234'

    - `admission_arm: optional "admin" or "delegate" or "share_recipient" or "unspecified" or null`

      How the member who viewed the report was admitted: an organization admin, a delegate (a member allowed to run reports on a limited scope), or a member the report was shared with.

      - `"admin"`

      - `"delegate"`

      - `"share_recipient"`

      - `"unspecified"`

    - `created_at: optional string`

      When this activity occurred.

      format: date-time

    - `organization_id: optional string or null`

      Organization ID this activity is associated with

    - `organization_uuid: optional string or null`

      Organization UUID where the activity occurred. Null when the activity is not tied to an organization (for example, login and logout events or calls to the Compliance API).

  - `ClaudeInsightsResourceAccessUpdated object`

    Which directory groups, or which values of one directory attribute, a member may run Smart Reports on (the member's delegated scope) changed: an organization admin set or revoked it, or Smart Reports itself (a system actor) revoked it when the member left the organization.

    - `type: optional "claude_insights_resource_access_updated"`

      default: claude_insights_resource_access_updated

    - `account_id: string`

      The member whose delegated scope changed, e.g. "user_01HX...".

    - `actor: APIActor or UserActor or UnauthenticatedUserActor or 9 more`

      - `APIActor object`

        - `type: optional "api_actor"`

          default: api_actor

        - `api_key_id: string`

        - `ip_address: string`

        - `user_agent: string`

      - `UserActor object`

        - `type: optional "user_actor"`

          default: user_actor

        - `email_address: string`

          format: email

        - `ip_address: string`

        - `user_agent: string`

        - `user_id: string`

      - `UnauthenticatedUserActor object`

        - `type: optional "unauthenticated_user_actor"`

          default: unauthenticated_user_actor

        - `ip_address: string`

        - `user_agent: string`

        - `unauthenticated_email_address: optional string or null`

          format: email

      - `AnthropicActor object`

        - `type: optional "anthropic_actor"`

          default: anthropic_actor

        - `email_address: optional string or null`

          format: email

      - `SystemActor object`

        Automated background processing performed by Anthropic systems, acting
        without a user or customer credential.

        - `type: optional "system_actor"`

          default: system_actor

        - `service: optional string or null`

          Name of the automated process that performed the action, when known.

      - `AgentActor object`

        An agent acting under its own identity rather than a user's.

        - `type: optional "agent_actor"`

          default: agent_actor

        - `agent_id: string`

          The agent's ID, such as "cagt_01HX...".

      - `AdminAPIKeyActor object`

        - `type: optional "admin_api_key_actor"`

          default: admin_api_key_actor

        - `admin_api_key_id: string`

        - `ip_address: string`

        - `user_agent: string`

      - `ServiceAccountActor object`

        - `type: optional "service_account_actor"`

          default: service_account_actor

        - `ip_address: string`

        - `service_account_id: string`

        - `user_agent: string`

      - `ScimDirectorySyncActor object`

        - `type: optional "scim_directory_sync_actor"`

          default: scim_directory_sync_actor

        - `directory_id: string`

        - `workos_event_id: string`

        - `idp_connection_type: optional string or null`

      - `FederatedIdentityActor object`

        A federated external workload authenticated via a verified OIDC token.

        Carries the verified issuer, subject, and audience claims from the
        presented JWT.

        - `type: optional "federated_identity_actor"`

          default: federated_identity_actor

        - `issuer: string`

        - `subject: string`

        - `audience: optional array of string`

        - `ip_address: optional string or null`

        - `user_agent: optional string or null`

      - `FederatedActor object`

        An external identity asserted by a trusted provider — a cloud-provider
        gateway or a customer-registered federation issuer — acting without an
        Anthropic-provisioned account or service account.

        - `type: optional "federated_actor"`

          default: federated_actor

        - `provider: Aws or Azure or Gcp or Oidc`

          - `Aws object`

            Asserting party: the AWS account the organization is bound to.

            - `type: optional "aws"`

              default: aws

            - `account_id: string`

            - `signed_principal: string`

              The AWS-signed ARN of the IAM principal that requested the token.

          - `Azure object`

            Asserting party: the Azure subscription the organization is bound to.

            - `type: optional "azure"`

              default: azure

            - `subscription_id: string`

          - `Gcp object`

            Asserting party: the GCP project the organization is bound to.

            - `type: optional "gcp"`

              default: gcp

            - `project_number: string`

          - `Oidc object`

            Asserting party: a customer-registered OIDC federation issuer.

            - `type: optional "oidc"`

              default: oidc

            - `issuer: optional string or null`

              The federation issuer's URL. Null when the presented credential failed verification.

        - `ip_address: optional string or null`

        - `subject: optional string or null`

          The provider's verified identifier for the caller; its form depends on the provider.

        - `user_agent: optional string or null`

      - `AttestedDeviceActor object`

        An attested mobile device authenticated via Apple App Attest.

        - `type: optional "attested_device_actor"`

          default: attested_device_actor

        - `external_client_id: string`

        - `kid_hash: string`

        - `ip_address: optional string or null`

        - `user_agent: optional string or null`

    - `id: optional string`

      Unique identifier for the activity e.g. 'activity_abcd1234'

    - `added_scim_group_ids: optional array of string`

      Directory groups this change added to the member's scope.

    - `added_scope_attribute: optional string or null`

      Directory attribute ("department" / "cost_center") of the added values below. Unset when no attribute value was added.

    - `added_scope_attribute_values: optional array of string`

      The values of that attribute this change added, as the directory carries them (customer directory text).

    - `created_at: optional string`

      When this activity occurred.

      format: date-time

    - `organization_id: optional string or null`

      Organization ID this activity is associated with

    - `organization_uuid: optional string or null`

      Organization UUID where the activity occurred. Null when the activity is not tied to an organization (for example, login and logout events or calls to the Compliance API).

    - `removed_scim_group_ids: optional array of string`

      Directory groups this change removed from the member's scope.

    - `removed_scope_attribute: optional string or null`

      Directory attribute of the removed values below. Unset when no attribute value was removed.

    - `removed_scope_attribute_values: optional array of string`

      The values of that attribute this change removed.

  - `ClaudePluginArchiveAccessed object`

    A version archive of a member-owned plugin, containing that member's own files, was downloaded.

    - `type: optional "claude_plugin_archive_accessed"`

      default: claude_plugin_archive_accessed

    - `actor: APIActor or UserActor or UnauthenticatedUserActor or 9 more`

      - `APIActor object`

        - `type: optional "api_actor"`

          default: api_actor

        - `api_key_id: string`

        - `ip_address: string`

        - `user_agent: string`

      - `UserActor object`

        - `type: optional "user_actor"`

          default: user_actor

        - `email_address: string`

          format: email

        - `ip_address: string`

        - `user_agent: string`

        - `user_id: string`

      - `UnauthenticatedUserActor object`

        - `type: optional "unauthenticated_user_actor"`

          default: unauthenticated_user_actor

        - `ip_address: string`

        - `user_agent: string`

        - `unauthenticated_email_address: optional string or null`

          format: email

      - `AnthropicActor object`

        - `type: optional "anthropic_actor"`

          default: anthropic_actor

        - `email_address: optional string or null`

          format: email

      - `SystemActor object`

        Automated background processing performed by Anthropic systems, acting
        without a user or customer credential.

        - `type: optional "system_actor"`

          default: system_actor

        - `service: optional string or null`

          Name of the automated process that performed the action, when known.

      - `AgentActor object`

        An agent acting under its own identity rather than a user's.

        - `type: optional "agent_actor"`

          default: agent_actor

        - `agent_id: string`

          The agent's ID, such as "cagt_01HX...".

      - `AdminAPIKeyActor object`

        - `type: optional "admin_api_key_actor"`

          default: admin_api_key_actor

        - `admin_api_key_id: string`

        - `ip_address: string`

        - `user_agent: string`

      - `ServiceAccountActor object`

        - `type: optional "service_account_actor"`

          default: service_account_actor

        - `ip_address: string`

        - `service_account_id: string`

        - `user_agent: string`

      - `ScimDirectorySyncActor object`

        - `type: optional "scim_directory_sync_actor"`

          default: scim_directory_sync_actor

        - `directory_id: string`

        - `workos_event_id: string`

        - `idp_connection_type: optional string or null`

      - `FederatedIdentityActor object`

        A federated external workload authenticated via a verified OIDC token.

        Carries the verified issuer, subject, and audience claims from the
        presented JWT.

        - `type: optional "federated_identity_actor"`

          default: federated_identity_actor

        - `issuer: string`

        - `subject: string`

        - `audience: optional array of string`

        - `ip_address: optional string or null`

        - `user_agent: optional string or null`

      - `FederatedActor object`

        An external identity asserted by a trusted provider — a cloud-provider
        gateway or a customer-registered federation issuer — acting without an
        Anthropic-provisioned account or service account.

        - `type: optional "federated_actor"`

          default: federated_actor

        - `provider: Aws or Azure or Gcp or Oidc`

          - `Aws object`

            Asserting party: the AWS account the organization is bound to.

            - `type: optional "aws"`

              default: aws

            - `account_id: string`

            - `signed_principal: string`

              The AWS-signed ARN of the IAM principal that requested the token.

          - `Azure object`

            Asserting party: the Azure subscription the organization is bound to.

            - `type: optional "azure"`

              default: azure

            - `subscription_id: string`

          - `Gcp object`

            Asserting party: the GCP project the organization is bound to.

            - `type: optional "gcp"`

              default: gcp

            - `project_number: string`

          - `Oidc object`

            Asserting party: a customer-registered OIDC federation issuer.

            - `type: optional "oidc"`

              default: oidc

            - `issuer: optional string or null`

              The federation issuer's URL. Null when the presented credential failed verification.

        - `ip_address: optional string or null`

        - `subject: optional string or null`

          The provider's verified identifier for the caller; its form depends on the provider.

        - `user_agent: optional string or null`

      - `AttestedDeviceActor object`

        An attested mobile device authenticated via Apple App Attest.

        - `type: optional "attested_device_actor"`

          default: attested_device_actor

        - `external_client_id: string`

        - `kid_hash: string`

        - `ip_address: optional string or null`

        - `user_agent: optional string or null`

    - `marketplace_id: string`

      The member's personal marketplace the plugin belongs to.

    - `owner_user_id: string`

      The member who owns the plugin.

    - `plugin_id: string`

      The plugin whose archive was downloaded.

    - `plugin_version_id: string`

      The version whose archive was downloaded.

    - `id: optional string`

      Unique identifier for the activity e.g. 'activity_abcd1234'

    - `created_at: optional string`

      When this activity occurred.

      format: date-time

    - `organization_id: optional string or null`

      Organization ID this activity is associated with

    - `organization_uuid: optional string or null`

      Organization UUID where the activity occurred. Null when the activity is not tied to an organization (for example, login and logout events or calls to the Compliance API).

  - `ClaudePluginDownloaded object`

    The archive of the plugin version a member was served was downloaded to install or update the plugin in one of the member's Claude apps (Claude in the browser, the Claude desktop app, Claude Code, or a cloud session). Recorded when the member explicitly installs, updates or downloads the plugin (user_action), and when a fetch creates the member's install record for the plugin — its first delivery to them, whether a background sync of a plugin distributed to them or their own first install, which then carries both records (first_delivery). A plugin the member enabled in Claude is on the feed as claude_plugin_enabled and its later delivery by a client's background sync is not recorded again; nor are re-syncs, or fetches that only display the plugin's files in the browser.

    - `type: optional "claude_plugin_downloaded"`

      default: claude_plugin_downloaded

    - `actor: APIActor or UserActor or UnauthenticatedUserActor or 9 more`

      - `APIActor object`

        - `type: optional "api_actor"`

          default: api_actor

        - `api_key_id: string`

        - `ip_address: string`

        - `user_agent: string`

      - `UserActor object`

        - `type: optional "user_actor"`

          default: user_actor

        - `email_address: string`

          format: email

        - `ip_address: string`

        - `user_agent: string`

        - `user_id: string`

      - `UnauthenticatedUserActor object`

        - `type: optional "unauthenticated_user_actor"`

          default: unauthenticated_user_actor

        - `ip_address: string`

        - `user_agent: string`

        - `unauthenticated_email_address: optional string or null`

          format: email

      - `AnthropicActor object`

        - `type: optional "anthropic_actor"`

          default: anthropic_actor

        - `email_address: optional string or null`

          format: email

      - `SystemActor object`

        Automated background processing performed by Anthropic systems, acting
        without a user or customer credential.

        - `type: optional "system_actor"`

          default: system_actor

        - `service: optional string or null`

          Name of the automated process that performed the action, when known.

      - `AgentActor object`

        An agent acting under its own identity rather than a user's.

        - `type: optional "agent_actor"`

          default: agent_actor

        - `agent_id: string`

          The agent's ID, such as "cagt_01HX...".

      - `AdminAPIKeyActor object`

        - `type: optional "admin_api_key_actor"`

          default: admin_api_key_actor

        - `admin_api_key_id: string`

        - `ip_address: string`

        - `user_agent: string`

      - `ServiceAccountActor object`

        - `type: optional "service_account_actor"`

          default: service_account_actor

        - `ip_address: string`

        - `service_account_id: string`

        - `user_agent: string`

      - `ScimDirectorySyncActor object`

        - `type: optional "scim_directory_sync_actor"`

          default: scim_directory_sync_actor

        - `directory_id: string`

        - `workos_event_id: string`

        - `idp_connection_type: optional string or null`

      - `FederatedIdentityActor object`

        A federated external workload authenticated via a verified OIDC token.

        Carries the verified issuer, subject, and audience claims from the
        presented JWT.

        - `type: optional "federated_identity_actor"`

          default: federated_identity_actor

        - `issuer: string`

        - `subject: string`

        - `audience: optional array of string`

        - `ip_address: optional string or null`

        - `user_agent: optional string or null`

      - `FederatedActor object`

        An external identity asserted by a trusted provider — a cloud-provider
        gateway or a customer-registered federation issuer — acting without an
        Anthropic-provisioned account or service account.

        - `type: optional "federated_actor"`

          default: federated_actor

        - `provider: Aws or Azure or Gcp or Oidc`

          - `Aws object`

            Asserting party: the AWS account the organization is bound to.

            - `type: optional "aws"`

              default: aws

            - `account_id: string`

            - `signed_principal: string`

              The AWS-signed ARN of the IAM principal that requested the token.

          - `Azure object`

            Asserting party: the Azure subscription the organization is bound to.

            - `type: optional "azure"`

              default: azure

            - `subscription_id: string`

          - `Gcp object`

            Asserting party: the GCP project the organization is bound to.

            - `type: optional "gcp"`

              default: gcp

            - `project_number: string`

          - `Oidc object`

            Asserting party: a customer-registered OIDC federation issuer.

            - `type: optional "oidc"`

              default: oidc

            - `issuer: optional string or null`

              The federation issuer's URL. Null when the presented credential failed verification.

        - `ip_address: optional string or null`

        - `subject: optional string or null`

          The provider's verified identifier for the caller; its form depends on the provider.

        - `user_agent: optional string or null`

      - `AttestedDeviceActor object`

        An attested mobile device authenticated via Apple App Attest.

        - `type: optional "attested_device_actor"`

          default: attested_device_actor

        - `external_client_id: string`

        - `kid_hash: string`

        - `ip_address: optional string or null`

        - `user_agent: optional string or null`

    - `marketplace_id: string`

      The marketplace the plugin belongs to.

    - `plugin_id: string`

      The plugin that was downloaded.

    - `id: optional string`

      Unique identifier for the activity e.g. 'activity_abcd1234'

    - `created_at: optional string`

      When this activity occurred.

      format: date-time

    - `organization_id: optional string or null`

      Organization ID this activity is associated with

    - `organization_uuid: optional string or null`

      Organization UUID where the activity occurred. Null when the activity is not tied to an organization (for example, login and logout events or calls to the Compliance API).

    - `plugin_version_id: optional string or null`

      The version whose archive was downloaded; unset for a plugin that predates version records.

    - `reason: optional "first_delivery" or "unspecified" or "user_action" or null`

      Why this download was recorded: the member's explicit action, or the archive's first delivery to them.

      - `"first_delivery"`

      - `"unspecified"`

      - `"user_action"`

  - `ClaudePluginListedWebRequestSitesAccepted object`

    The new sites in a plugin version were accepted for the organization by an admin, so Claude can reach them.

    - `type: optional "claude_plugin_listed_web_request_sites_accepted"`

      default: claude_plugin_listed_web_request_sites_accepted

    - `actor: APIActor or UserActor or UnauthenticatedUserActor or 9 more`

      - `APIActor object`

        - `type: optional "api_actor"`

          default: api_actor

        - `api_key_id: string`

        - `ip_address: string`

        - `user_agent: string`

      - `UserActor object`

        - `type: optional "user_actor"`

          default: user_actor

        - `email_address: string`

          format: email

        - `ip_address: string`

        - `user_agent: string`

        - `user_id: string`

      - `UnauthenticatedUserActor object`

        - `type: optional "unauthenticated_user_actor"`

          default: unauthenticated_user_actor

        - `ip_address: string`

        - `user_agent: string`

        - `unauthenticated_email_address: optional string or null`

          format: email

      - `AnthropicActor object`

        - `type: optional "anthropic_actor"`

          default: anthropic_actor

        - `email_address: optional string or null`

          format: email

      - `SystemActor object`

        Automated background processing performed by Anthropic systems, acting
        without a user or customer credential.

        - `type: optional "system_actor"`

          default: system_actor

        - `service: optional string or null`

          Name of the automated process that performed the action, when known.

      - `AgentActor object`

        An agent acting under its own identity rather than a user's.

        - `type: optional "agent_actor"`

          default: agent_actor

        - `agent_id: string`

          The agent's ID, such as "cagt_01HX...".

      - `AdminAPIKeyActor object`

        - `type: optional "admin_api_key_actor"`

          default: admin_api_key_actor

        - `admin_api_key_id: string`

        - `ip_address: string`

        - `user_agent: string`

      - `ServiceAccountActor object`

        - `type: optional "service_account_actor"`

          default: service_account_actor

        - `ip_address: string`

        - `service_account_id: string`

        - `user_agent: string`

      - `ScimDirectorySyncActor object`

        - `type: optional "scim_directory_sync_actor"`

          default: scim_directory_sync_actor

        - `directory_id: string`

        - `workos_event_id: string`

        - `idp_connection_type: optional string or null`

      - `FederatedIdentityActor object`

        A federated external workload authenticated via a verified OIDC token.

        Carries the verified issuer, subject, and audience claims from the
        presented JWT.

        - `type: optional "federated_identity_actor"`

          default: federated_identity_actor

        - `issuer: string`

        - `subject: string`

        - `audience: optional array of string`

        - `ip_address: optional string or null`

        - `user_agent: optional string or null`

      - `FederatedActor object`

        An external identity asserted by a trusted provider — a cloud-provider
        gateway or a customer-registered federation issuer — acting without an
        Anthropic-provisioned account or service account.

        - `type: optional "federated_actor"`

          default: federated_actor

        - `provider: Aws or Azure or Gcp or Oidc`

          - `Aws object`

            Asserting party: the AWS account the organization is bound to.

            - `type: optional "aws"`

              default: aws

            - `account_id: string`

            - `signed_principal: string`

              The AWS-signed ARN of the IAM principal that requested the token.

          - `Azure object`

            Asserting party: the Azure subscription the organization is bound to.

            - `type: optional "azure"`

              default: azure

            - `subscription_id: string`

          - `Gcp object`

            Asserting party: the GCP project the organization is bound to.

            - `type: optional "gcp"`

              default: gcp

            - `project_number: string`

          - `Oidc object`

            Asserting party: a customer-registered OIDC federation issuer.

            - `type: optional "oidc"`

              default: oidc

            - `issuer: optional string or null`

              The federation issuer's URL. Null when the presented credential failed verification.

        - `ip_address: optional string or null`

        - `subject: optional string or null`

          The provider's verified identifier for the caller; its form depends on the provider.

        - `user_agent: optional string or null`

      - `AttestedDeviceActor object`

        An attested mobile device authenticated via Apple App Attest.

        - `type: optional "attested_device_actor"`

          default: attested_device_actor

        - `external_client_id: string`

        - `kid_hash: string`

        - `ip_address: optional string or null`

        - `user_agent: optional string or null`

    - `marketplace_id: string`

      The marketplace the plugin belongs to.

    - `opened_site_count: number`

      How many sites this change opened for the organization.

    - `plugin_id: string`

      The plugin whose new sites were accepted.

    - `plugin_version_id: string`

      The version whose sites were accepted.

    - `id: optional string`

      Unique identifier for the activity e.g. 'activity_abcd1234'

    - `created_at: optional string`

      When this activity occurred.

      format: date-time

    - `organization_id: optional string or null`

      Organization ID this activity is associated with

    - `organization_uuid: optional string or null`

      Organization UUID where the activity occurred. Null when the activity is not tied to an organization (for example, login and logout events or calls to the Compliance API).

    - `previous_plugin_version_id: optional string or null`

      The version whose sites the organization had accepted before this change. Unset when there was none.

  - `ClaudePluginSecurityScanOverrideUpdated object`

    An administrator allowed a plugin version despite its security scan's verdict, or that allowance was revoked.

    - `type: optional "claude_plugin_security_scan_override_updated"`

      default: claude_plugin_security_scan_override_updated

    - `action: "allowed" or "revoked" or "unspecified"`

      Whether the allowance was recorded or revoked.

      - `"allowed"`

      - `"revoked"`

      - `"unspecified"`

    - `actor: APIActor or UserActor or UnauthenticatedUserActor or 9 more`

      - `APIActor object`

        - `type: optional "api_actor"`

          default: api_actor

        - `api_key_id: string`

        - `ip_address: string`

        - `user_agent: string`

      - `UserActor object`

        - `type: optional "user_actor"`

          default: user_actor

        - `email_address: string`

          format: email

        - `ip_address: string`

        - `user_agent: string`

        - `user_id: string`

      - `UnauthenticatedUserActor object`

        - `type: optional "unauthenticated_user_actor"`

          default: unauthenticated_user_actor

        - `ip_address: string`

        - `user_agent: string`

        - `unauthenticated_email_address: optional string or null`

          format: email

      - `AnthropicActor object`

        - `type: optional "anthropic_actor"`

          default: anthropic_actor

        - `email_address: optional string or null`

          format: email

      - `SystemActor object`

        Automated background processing performed by Anthropic systems, acting
        without a user or customer credential.

        - `type: optional "system_actor"`

          default: system_actor

        - `service: optional string or null`

          Name of the automated process that performed the action, when known.

      - `AgentActor object`

        An agent acting under its own identity rather than a user's.

        - `type: optional "agent_actor"`

          default: agent_actor

        - `agent_id: string`

          The agent's ID, such as "cagt_01HX...".

      - `AdminAPIKeyActor object`

        - `type: optional "admin_api_key_actor"`

          default: admin_api_key_actor

        - `admin_api_key_id: string`

        - `ip_address: string`

        - `user_agent: string`

      - `ServiceAccountActor object`

        - `type: optional "service_account_actor"`

          default: service_account_actor

        - `ip_address: string`

        - `service_account_id: string`

        - `user_agent: string`

      - `ScimDirectorySyncActor object`

        - `type: optional "scim_directory_sync_actor"`

          default: scim_directory_sync_actor

        - `directory_id: string`

        - `workos_event_id: string`

        - `idp_connection_type: optional string or null`

      - `FederatedIdentityActor object`

        A federated external workload authenticated via a verified OIDC token.

        Carries the verified issuer, subject, and audience claims from the
        presented JWT.

        - `type: optional "federated_identity_actor"`

          default: federated_identity_actor

        - `issuer: string`

        - `subject: string`

        - `audience: optional array of string`

        - `ip_address: optional string or null`

        - `user_agent: optional string or null`

      - `FederatedActor object`

        An external identity asserted by a trusted provider — a cloud-provider
        gateway or a customer-registered federation issuer — acting without an
        Anthropic-provisioned account or service account.

        - `type: optional "federated_actor"`

          default: federated_actor

        - `provider: Aws or Azure or Gcp or Oidc`

          - `Aws object`

            Asserting party: the AWS account the organization is bound to.

            - `type: optional "aws"`

              default: aws

            - `account_id: string`

            - `signed_principal: string`

              The AWS-signed ARN of the IAM principal that requested the token.

          - `Azure object`

            Asserting party: the Azure subscription the organization is bound to.

            - `type: optional "azure"`

              default: azure

            - `subscription_id: string`

          - `Gcp object`

            Asserting party: the GCP project the organization is bound to.

            - `type: optional "gcp"`

              default: gcp

            - `project_number: string`

          - `Oidc object`

            Asserting party: a customer-registered OIDC federation issuer.

            - `type: optional "oidc"`

              default: oidc

            - `issuer: optional string or null`

              The federation issuer's URL. Null when the presented credential failed verification.

        - `ip_address: optional string or null`

        - `subject: optional string or null`

          The provider's verified identifier for the caller; its form depends on the provider.

        - `user_agent: optional string or null`

      - `AttestedDeviceActor object`

        An attested mobile device authenticated via Apple App Attest.

        - `type: optional "attested_device_actor"`

          default: attested_device_actor

        - `external_client_id: string`

        - `kid_hash: string`

        - `ip_address: optional string or null`

        - `user_agent: optional string or null`

    - `marketplace_id: string`

      The marketplace the plugin belongs to.

    - `plugin_id: string`

      Identifier of the plugin.

    - `plugin_version: string`

      Version of the plugin the decision applies to, as the security scan reported it.

    - `plugin_version_id: string`

      Identifier of the plugin version the decision applies to.

    - `revocation_reason: "admin" or "superseded" or "unspecified"`

      Why the allowance was revoked: admin when an administrator revoked it; superseded when the system revoked it because a newer completed scan replaced the allowed one or the allowed scan was no longer on record; unspecified when the allowance was recorded. The system records a superseded revocation only when an administrator next allows or revokes on the version, so the event can come long after the allowance stopped applying, or not at all.

      - `"admin"`

      - `"superseded"`

      - `"unspecified"`

    - `scan_id: string`

      Identifier of the security scan whose verdict the decision applies to.

    - `id: optional string`

      Unique identifier for the activity e.g. 'activity_abcd1234'

    - `allowed_at: optional string or null`

      When the allowance was recorded (on a revocation, when the revoked allowance had been recorded).

      format: date-time

    - `allowed_by_user_id: optional string or null`

      On a revocation, the administrator who had recorded the allowance; null on an allow, where the event's actor is the administrator who allowed it.

    - `created_at: optional string`

      When this activity occurred.

      format: date-time

    - `organization_id: optional string or null`

      Organization ID this activity is associated with

    - `organization_uuid: optional string or null`

      Organization UUID where the activity occurred. Null when the activity is not tied to an organization (for example, login and logout events or calls to the Compliance API).

    - `scan: optional object or null`

      A snapshot of the security scan in effect for the version at that moment; null when the version had no scan or the scan's result could not be read.

      - `assessment: "fail" or "pass" or "unknown" or 2 more`

        The Anthropic security scan's own verdict.

        - `"fail"`

        - `"pass"`

        - `"unknown"`

        - `"unspecified"`

        - `"warn"`

      - `combined_assessment: "fail" or "pass" or "unknown" or 2 more`

        The scan's overall verdict; never less strict than assessment. From least to most strict: pass, warn, unknown, fail.

        - `"fail"`

        - `"pass"`

        - `"unknown"`

        - `"unspecified"`

        - `"warn"`

      - `scan_id: string`

        Identifier of the scan described here. It differs from the event's scan_id when a newer completed scan had replaced the allowed one, or the allowed scan was no longer on record.

      - `content_hash: optional string or null`

        A fingerprint of the scanned files: scans with the same value scanned the same content. Null when the scan had not completed, or was recorded before fingerprints were kept.

      - `reason: optional string or null`

        The main reason code behind the scan's own warn or fail verdict, for example "covert-record-tampering".

      - `secondary_reasons: optional array of string`

        Further reason codes the scan reported.

  - `ClaudePluginServedVersionUpdated object`

    A plugin's served version was updated: an administrator or the owner chose a version, a saved or synchronized version became the served version, or an accepted library submission was published into the plugin.

    - `type: optional "claude_plugin_served_version_updated"`

      default: claude_plugin_served_version_updated

    - `actor: APIActor or UserActor or UnauthenticatedUserActor or 9 more`

      - `APIActor object`

        - `type: optional "api_actor"`

          default: api_actor

        - `api_key_id: string`

        - `ip_address: string`

        - `user_agent: string`

      - `UserActor object`

        - `type: optional "user_actor"`

          default: user_actor

        - `email_address: string`

          format: email

        - `ip_address: string`

        - `user_agent: string`

        - `user_id: string`

      - `UnauthenticatedUserActor object`

        - `type: optional "unauthenticated_user_actor"`

          default: unauthenticated_user_actor

        - `ip_address: string`

        - `user_agent: string`

        - `unauthenticated_email_address: optional string or null`

          format: email

      - `AnthropicActor object`

        - `type: optional "anthropic_actor"`

          default: anthropic_actor

        - `email_address: optional string or null`

          format: email

      - `SystemActor object`

        Automated background processing performed by Anthropic systems, acting
        without a user or customer credential.

        - `type: optional "system_actor"`

          default: system_actor

        - `service: optional string or null`

          Name of the automated process that performed the action, when known.

      - `AgentActor object`

        An agent acting under its own identity rather than a user's.

        - `type: optional "agent_actor"`

          default: agent_actor

        - `agent_id: string`

          The agent's ID, such as "cagt_01HX...".

      - `AdminAPIKeyActor object`

        - `type: optional "admin_api_key_actor"`

          default: admin_api_key_actor

        - `admin_api_key_id: string`

        - `ip_address: string`

        - `user_agent: string`

      - `ServiceAccountActor object`

        - `type: optional "service_account_actor"`

          default: service_account_actor

        - `ip_address: string`

        - `service_account_id: string`

        - `user_agent: string`

      - `ScimDirectorySyncActor object`

        - `type: optional "scim_directory_sync_actor"`

          default: scim_directory_sync_actor

        - `directory_id: string`

        - `workos_event_id: string`

        - `idp_connection_type: optional string or null`

      - `FederatedIdentityActor object`

        A federated external workload authenticated via a verified OIDC token.

        Carries the verified issuer, subject, and audience claims from the
        presented JWT.

        - `type: optional "federated_identity_actor"`

          default: federated_identity_actor

        - `issuer: string`

        - `subject: string`

        - `audience: optional array of string`

        - `ip_address: optional string or null`

        - `user_agent: optional string or null`

      - `FederatedActor object`

        An external identity asserted by a trusted provider — a cloud-provider
        gateway or a customer-registered federation issuer — acting without an
        Anthropic-provisioned account or service account.

        - `type: optional "federated_actor"`

          default: federated_actor

        - `provider: Aws or Azure or Gcp or Oidc`

          - `Aws object`

            Asserting party: the AWS account the organization is bound to.

            - `type: optional "aws"`

              default: aws

            - `account_id: string`

            - `signed_principal: string`

              The AWS-signed ARN of the IAM principal that requested the token.

          - `Azure object`

            Asserting party: the Azure subscription the organization is bound to.

            - `type: optional "azure"`

              default: azure

            - `subscription_id: string`

          - `Gcp object`

            Asserting party: the GCP project the organization is bound to.

            - `type: optional "gcp"`

              default: gcp

            - `project_number: string`

          - `Oidc object`

            Asserting party: a customer-registered OIDC federation issuer.

            - `type: optional "oidc"`

              default: oidc

            - `issuer: optional string or null`

              The federation issuer's URL. Null when the presented credential failed verification.

        - `ip_address: optional string or null`

        - `subject: optional string or null`

          The provider's verified identifier for the caller; its form depends on the provider.

        - `user_agent: optional string or null`

      - `AttestedDeviceActor object`

        An attested mobile device authenticated via Apple App Attest.

        - `type: optional "attested_device_actor"`

          default: attested_device_actor

        - `external_client_id: string`

        - `kid_hash: string`

        - `ip_address: optional string or null`

        - `user_agent: optional string or null`

    - `marketplace_id: string`

      The marketplace the plugin belongs to.

    - `plugin_id: string`

      The plugin whose served version was updated.

    - `to_plugin_version_id: string`

      The served version after the update.

    - `trigger: "library_publish" or "manual" or "marketplace_sync" or 2 more`

      What caused the update.

      - `"library_publish"`

      - `"manual"`

      - `"marketplace_sync"`

      - `"save"`

      - `"unspecified"`

    - `id: optional string`

      Unique identifier for the activity e.g. 'activity_abcd1234'

    - `created_at: optional string`

      When this activity occurred.

      format: date-time

    - `from_plugin_version_id: optional string or null`

      The served version before the update; the same as to_plugin_version_id when the update kept the served version. Unset when the plugin had no served version.

    - `organization_id: optional string or null`

      Organization ID this activity is associated with

    - `organization_uuid: optional string or null`

      Organization UUID where the activity occurred. Null when the activity is not tied to an organization (for example, login and logout events or calls to the Compliance API).

  - `ClaudePluginVersionCreated object`

    A new version of a plugin was created.

    - `type: optional "claude_plugin_version_created"`

      default: claude_plugin_version_created

    - `actor: APIActor or UserActor or UnauthenticatedUserActor or 9 more`

      - `APIActor object`

        - `type: optional "api_actor"`

          default: api_actor

        - `api_key_id: string`

        - `ip_address: string`

        - `user_agent: string`

      - `UserActor object`

        - `type: optional "user_actor"`

          default: user_actor

        - `email_address: string`

          format: email

        - `ip_address: string`

        - `user_agent: string`

        - `user_id: string`

      - `UnauthenticatedUserActor object`

        - `type: optional "unauthenticated_user_actor"`

          default: unauthenticated_user_actor

        - `ip_address: string`

        - `user_agent: string`

        - `unauthenticated_email_address: optional string or null`

          format: email

      - `AnthropicActor object`

        - `type: optional "anthropic_actor"`

          default: anthropic_actor

        - `email_address: optional string or null`

          format: email

      - `SystemActor object`

        Automated background processing performed by Anthropic systems, acting
        without a user or customer credential.

        - `type: optional "system_actor"`

          default: system_actor

        - `service: optional string or null`

          Name of the automated process that performed the action, when known.

      - `AgentActor object`

        An agent acting under its own identity rather than a user's.

        - `type: optional "agent_actor"`

          default: agent_actor

        - `agent_id: string`

          The agent's ID, such as "cagt_01HX...".

      - `AdminAPIKeyActor object`

        - `type: optional "admin_api_key_actor"`

          default: admin_api_key_actor

        - `admin_api_key_id: string`

        - `ip_address: string`

        - `user_agent: string`

      - `ServiceAccountActor object`

        - `type: optional "service_account_actor"`

          default: service_account_actor

        - `ip_address: string`

        - `service_account_id: string`

        - `user_agent: string`

      - `ScimDirectorySyncActor object`

        - `type: optional "scim_directory_sync_actor"`

          default: scim_directory_sync_actor

        - `directory_id: string`

        - `workos_event_id: string`

        - `idp_connection_type: optional string or null`

      - `FederatedIdentityActor object`

        A federated external workload authenticated via a verified OIDC token.

        Carries the verified issuer, subject, and audience claims from the
        presented JWT.

        - `type: optional "federated_identity_actor"`

          default: federated_identity_actor

        - `issuer: string`

        - `subject: string`

        - `audience: optional array of string`

        - `ip_address: optional string or null`

        - `user_agent: optional string or null`

      - `FederatedActor object`

        An external identity asserted by a trusted provider — a cloud-provider
        gateway or a customer-registered federation issuer — acting without an
        Anthropic-provisioned account or service account.

        - `type: optional "federated_actor"`

          default: federated_actor

        - `provider: Aws or Azure or Gcp or Oidc`

          - `Aws object`

            Asserting party: the AWS account the organization is bound to.

            - `type: optional "aws"`

              default: aws

            - `account_id: string`

            - `signed_principal: string`

              The AWS-signed ARN of the IAM principal that requested the token.

          - `Azure object`

            Asserting party: the Azure subscription the organization is bound to.

            - `type: optional "azure"`

              default: azure

            - `subscription_id: string`

          - `Gcp object`

            Asserting party: the GCP project the organization is bound to.

            - `type: optional "gcp"`

              default: gcp

            - `project_number: string`

          - `Oidc object`

            Asserting party: a customer-registered OIDC federation issuer.

            - `type: optional "oidc"`

              default: oidc

            - `issuer: optional string or null`

              The federation issuer's URL. Null when the presented credential failed verification.

        - `ip_address: optional string or null`

        - `subject: optional string or null`

          The provider's verified identifier for the caller; its form depends on the provider.

        - `user_agent: optional string or null`

      - `AttestedDeviceActor object`

        An attested mobile device authenticated via Apple App Attest.

        - `type: optional "attested_device_actor"`

          default: attested_device_actor

        - `external_client_id: string`

        - `kid_hash: string`

        - `ip_address: optional string or null`

        - `user_agent: optional string or null`

    - `is_initial_version: boolean`

      Whether this version also created the plugin (its first version).

    - `marketplace_id: string`

      The marketplace the plugin belongs to.

    - `origin: "library_publish" or "marketplace_sync" or "unspecified" or "upload"`

      How the version came to exist.

      - `"library_publish"`

      - `"marketplace_sync"`

      - `"unspecified"`

      - `"upload"`

    - `plugin_id: string`

      The plugin that gained a version.

    - `plugin_version_id: string`

      The new version.

    - `id: optional string`

      Unique identifier for the activity e.g. 'activity_abcd1234'

    - `became_served_version: optional boolean or null`

      Whether this became the plugin's served version as soon as it was created; if so, there may be no claude_plugin_served_version_updated record for the change. When false, the served version stayed as it was, and making this the served version later is recorded as claude_plugin_served_version_updated.

    - `created_at: optional string`

      When this activity occurred.

      format: date-time

    - `organization_id: optional string or null`

      Organization ID this activity is associated with

    - `organization_uuid: optional string or null`

      Organization UUID where the activity occurred. Null when the activity is not tied to an organization (for example, login and logout events or calls to the Compliance API).

  - `ClaudeProjectSyncSourceCreated object`

    A sync source was connected to a Claude project's knowledge base.

    - `type: optional "claude_project_sync_source_created"`

      default: claude_project_sync_source_created

    - `actor: APIActor or UserActor or UnauthenticatedUserActor or 9 more`

      - `APIActor object`

        - `type: optional "api_actor"`

          default: api_actor

        - `api_key_id: string`

        - `ip_address: string`

        - `user_agent: string`

      - `UserActor object`

        - `type: optional "user_actor"`

          default: user_actor

        - `email_address: string`

          format: email

        - `ip_address: string`

        - `user_agent: string`

        - `user_id: string`

      - `UnauthenticatedUserActor object`

        - `type: optional "unauthenticated_user_actor"`

          default: unauthenticated_user_actor

        - `ip_address: string`

        - `user_agent: string`

        - `unauthenticated_email_address: optional string or null`

          format: email

      - `AnthropicActor object`

        - `type: optional "anthropic_actor"`

          default: anthropic_actor

        - `email_address: optional string or null`

          format: email

      - `SystemActor object`

        Automated background processing performed by Anthropic systems, acting
        without a user or customer credential.

        - `type: optional "system_actor"`

          default: system_actor

        - `service: optional string or null`

          Name of the automated process that performed the action, when known.

      - `AgentActor object`

        An agent acting under its own identity rather than a user's.

        - `type: optional "agent_actor"`

          default: agent_actor

        - `agent_id: string`

          The agent's ID, such as "cagt_01HX...".

      - `AdminAPIKeyActor object`

        - `type: optional "admin_api_key_actor"`

          default: admin_api_key_actor

        - `admin_api_key_id: string`

        - `ip_address: string`

        - `user_agent: string`

      - `ServiceAccountActor object`

        - `type: optional "service_account_actor"`

          default: service_account_actor

        - `ip_address: string`

        - `service_account_id: string`

        - `user_agent: string`

      - `ScimDirectorySyncActor object`

        - `type: optional "scim_directory_sync_actor"`

          default: scim_directory_sync_actor

        - `directory_id: string`

        - `workos_event_id: string`

        - `idp_connection_type: optional string or null`

      - `FederatedIdentityActor object`

        A federated external workload authenticated via a verified OIDC token.

        Carries the verified issuer, subject, and audience claims from the
        presented JWT.

        - `type: optional "federated_identity_actor"`

          default: federated_identity_actor

        - `issuer: string`

        - `subject: string`

        - `audience: optional array of string`

        - `ip_address: optional string or null`

        - `user_agent: optional string or null`

      - `FederatedActor object`

        An external identity asserted by a trusted provider — a cloud-provider
        gateway or a customer-registered federation issuer — acting without an
        Anthropic-provisioned account or service account.

        - `type: optional "federated_actor"`

          default: federated_actor

        - `provider: Aws or Azure or Gcp or Oidc`

          - `Aws object`

            Asserting party: the AWS account the organization is bound to.

            - `type: optional "aws"`

              default: aws

            - `account_id: string`

            - `signed_principal: string`

              The AWS-signed ARN of the IAM principal that requested the token.

          - `Azure object`

            Asserting party: the Azure subscription the organization is bound to.

            - `type: optional "azure"`

              default: azure

            - `subscription_id: string`

          - `Gcp object`

            Asserting party: the GCP project the organization is bound to.

            - `type: optional "gcp"`

              default: gcp

            - `project_number: string`

          - `Oidc object`

            Asserting party: a customer-registered OIDC federation issuer.

            - `type: optional "oidc"`

              default: oidc

            - `issuer: optional string or null`

              The federation issuer's URL. Null when the presented credential failed verification.

        - `ip_address: optional string or null`

        - `subject: optional string or null`

          The provider's verified identifier for the caller; its form depends on the provider.

        - `user_agent: optional string or null`

      - `AttestedDeviceActor object`

        An attested mobile device authenticated via Apple App Attest.

        - `type: optional "attested_device_actor"`

          default: attested_device_actor

        - `external_client_id: string`

        - `kid_hash: string`

        - `ip_address: optional string or null`

        - `user_agent: optional string or null`

    - `claude_project_id: string`

      Tagged ID of the project the sync source was connected to.

    - `claude_project_sync_source_id: string`

      Tagged ID of the per-project sync source that was created.

    - `provider: string`

      The external provider backing the sync source, e.g. `github`, `google_drive`, `outline`, `slack`, `salesforce`, `google_calendar`, `gmail`, `asana`, or `mcp_resources`.

    - `id: optional string`

      Unique identifier for the activity e.g. 'activity_abcd1234'

    - `created_at: optional string`

      When this activity occurred.

      format: date-time

    - `organization_id: optional string or null`

      Organization ID this activity is associated with

    - `organization_uuid: optional string or null`

      Organization UUID where the activity occurred. Null when the activity is not tied to an organization (for example, login and logout events or calls to the Compliance API).

    - `resource_descriptor: optional string or null`

      A short provider-specific identifier for the external resource that was connected, e.g. `owner/repo` for GitHub or a file ID for Google Drive.

  - `ClaudeProjectSyncSourceDeleted object`

    A sync source was disconnected from a Claude project's knowledge base.

    - `type: optional "claude_project_sync_source_deleted"`

      default: claude_project_sync_source_deleted

    - `actor: APIActor or UserActor or UnauthenticatedUserActor or 9 more`

      - `APIActor object`

        - `type: optional "api_actor"`

          default: api_actor

        - `api_key_id: string`

        - `ip_address: string`

        - `user_agent: string`

      - `UserActor object`

        - `type: optional "user_actor"`

          default: user_actor

        - `email_address: string`

          format: email

        - `ip_address: string`

        - `user_agent: string`

        - `user_id: string`

      - `UnauthenticatedUserActor object`

        - `type: optional "unauthenticated_user_actor"`

          default: unauthenticated_user_actor

        - `ip_address: string`

        - `user_agent: string`

        - `unauthenticated_email_address: optional string or null`

          format: email

      - `AnthropicActor object`

        - `type: optional "anthropic_actor"`

          default: anthropic_actor

        - `email_address: optional string or null`

          format: email

      - `SystemActor object`

        Automated background processing performed by Anthropic systems, acting
        without a user or customer credential.

        - `type: optional "system_actor"`

          default: system_actor

        - `service: optional string or null`

          Name of the automated process that performed the action, when known.

      - `AgentActor object`

        An agent acting under its own identity rather than a user's.

        - `type: optional "agent_actor"`

          default: agent_actor

        - `agent_id: string`

          The agent's ID, such as "cagt_01HX...".

      - `AdminAPIKeyActor object`

        - `type: optional "admin_api_key_actor"`

          default: admin_api_key_actor

        - `admin_api_key_id: string`

        - `ip_address: string`

        - `user_agent: string`

      - `ServiceAccountActor object`

        - `type: optional "service_account_actor"`

          default: service_account_actor

        - `ip_address: string`

        - `service_account_id: string`

        - `user_agent: string`

      - `ScimDirectorySyncActor object`

        - `type: optional "scim_directory_sync_actor"`

          default: scim_directory_sync_actor

        - `directory_id: string`

        - `workos_event_id: string`

        - `idp_connection_type: optional string or null`

      - `FederatedIdentityActor object`

        A federated external workload authenticated via a verified OIDC token.

        Carries the verified issuer, subject, and audience claims from the
        presented JWT.

        - `type: optional "federated_identity_actor"`

          default: federated_identity_actor

        - `issuer: string`

        - `subject: string`

        - `audience: optional array of string`

        - `ip_address: optional string or null`

        - `user_agent: optional string or null`

      - `FederatedActor object`

        An external identity asserted by a trusted provider — a cloud-provider
        gateway or a customer-registered federation issuer — acting without an
        Anthropic-provisioned account or service account.

        - `type: optional "federated_actor"`

          default: federated_actor

        - `provider: Aws or Azure or Gcp or Oidc`

          - `Aws object`

            Asserting party: the AWS account the organization is bound to.

            - `type: optional "aws"`

              default: aws

            - `account_id: string`

            - `signed_principal: string`

              The AWS-signed ARN of the IAM principal that requested the token.

          - `Azure object`

            Asserting party: the Azure subscription the organization is bound to.

            - `type: optional "azure"`

              default: azure

            - `subscription_id: string`

          - `Gcp object`

            Asserting party: the GCP project the organization is bound to.

            - `type: optional "gcp"`

              default: gcp

            - `project_number: string`

          - `Oidc object`

            Asserting party: a customer-registered OIDC federation issuer.

            - `type: optional "oidc"`

              default: oidc

            - `issuer: optional string or null`

              The federation issuer's URL. Null when the presented credential failed verification.

        - `ip_address: optional string or null`

        - `subject: optional string or null`

          The provider's verified identifier for the caller; its form depends on the provider.

        - `user_agent: optional string or null`

      - `AttestedDeviceActor object`

        An attested mobile device authenticated via Apple App Attest.

        - `type: optional "attested_device_actor"`

          default: attested_device_actor

        - `external_client_id: string`

        - `kid_hash: string`

        - `ip_address: optional string or null`

        - `user_agent: optional string or null`

    - `claude_project_id: string`

      Tagged ID of the project the sync source was disconnected from.

    - `claude_project_sync_source_id: string`

      Tagged ID of the per-project sync source that was deleted.

    - `provider: string`

      The external provider backing the sync source. Always `unspecified` for deletion events.

    - `id: optional string`

      Unique identifier for the activity e.g. 'activity_abcd1234'

    - `created_at: optional string`

      When this activity occurred.

      format: date-time

    - `organization_id: optional string or null`

      Organization ID this activity is associated with

    - `organization_uuid: optional string or null`

      Organization UUID where the activity occurred. Null when the activity is not tied to an organization (for example, login and logout events or calls to the Compliance API).

  - `ClaudeProjectSyncSourceUpdated object`

    A Claude project sync source's configuration was updated.

    - `type: optional "claude_project_sync_source_updated"`

      default: claude_project_sync_source_updated

    - `actor: APIActor or UserActor or UnauthenticatedUserActor or 9 more`

      - `APIActor object`

        - `type: optional "api_actor"`

          default: api_actor

        - `api_key_id: string`

        - `ip_address: string`

        - `user_agent: string`

      - `UserActor object`

        - `type: optional "user_actor"`

          default: user_actor

        - `email_address: string`

          format: email

        - `ip_address: string`

        - `user_agent: string`

        - `user_id: string`

      - `UnauthenticatedUserActor object`

        - `type: optional "unauthenticated_user_actor"`

          default: unauthenticated_user_actor

        - `ip_address: string`

        - `user_agent: string`

        - `unauthenticated_email_address: optional string or null`

          format: email

      - `AnthropicActor object`

        - `type: optional "anthropic_actor"`

          default: anthropic_actor

        - `email_address: optional string or null`

          format: email

      - `SystemActor object`

        Automated background processing performed by Anthropic systems, acting
        without a user or customer credential.

        - `type: optional "system_actor"`

          default: system_actor

        - `service: optional string or null`

          Name of the automated process that performed the action, when known.

      - `AgentActor object`

        An agent acting under its own identity rather than a user's.

        - `type: optional "agent_actor"`

          default: agent_actor

        - `agent_id: string`

          The agent's ID, such as "cagt_01HX...".

      - `AdminAPIKeyActor object`

        - `type: optional "admin_api_key_actor"`

          default: admin_api_key_actor

        - `admin_api_key_id: string`

        - `ip_address: string`

        - `user_agent: string`

      - `ServiceAccountActor object`

        - `type: optional "service_account_actor"`

          default: service_account_actor

        - `ip_address: string`

        - `service_account_id: string`

        - `user_agent: string`

      - `ScimDirectorySyncActor object`

        - `type: optional "scim_directory_sync_actor"`

          default: scim_directory_sync_actor

        - `directory_id: string`

        - `workos_event_id: string`

        - `idp_connection_type: optional string or null`

      - `FederatedIdentityActor object`

        A federated external workload authenticated via a verified OIDC token.

        Carries the verified issuer, subject, and audience claims from the
        presented JWT.

        - `type: optional "federated_identity_actor"`

          default: federated_identity_actor

        - `issuer: string`

        - `subject: string`

        - `audience: optional array of string`

        - `ip_address: optional string or null`

        - `user_agent: optional string or null`

      - `FederatedActor object`

        An external identity asserted by a trusted provider — a cloud-provider
        gateway or a customer-registered federation issuer — acting without an
        Anthropic-provisioned account or service account.

        - `type: optional "federated_actor"`

          default: federated_actor

        - `provider: Aws or Azure or Gcp or Oidc`

          - `Aws object`

            Asserting party: the AWS account the organization is bound to.

            - `type: optional "aws"`

              default: aws

            - `account_id: string`

            - `signed_principal: string`

              The AWS-signed ARN of the IAM principal that requested the token.

          - `Azure object`

            Asserting party: the Azure subscription the organization is bound to.

            - `type: optional "azure"`

              default: azure

            - `subscription_id: string`

          - `Gcp object`

            Asserting party: the GCP project the organization is bound to.

            - `type: optional "gcp"`

              default: gcp

            - `project_number: string`

          - `Oidc object`

            Asserting party: a customer-registered OIDC federation issuer.

            - `type: optional "oidc"`

              default: oidc

            - `issuer: optional string or null`

              The federation issuer's URL. Null when the presented credential failed verification.

        - `ip_address: optional string or null`

        - `subject: optional string or null`

          The provider's verified identifier for the caller; its form depends on the provider.

        - `user_agent: optional string or null`

      - `AttestedDeviceActor object`

        An attested mobile device authenticated via Apple App Attest.

        - `type: optional "attested_device_actor"`

          default: attested_device_actor

        - `external_client_id: string`

        - `kid_hash: string`

        - `ip_address: optional string or null`

        - `user_agent: optional string or null`

    - `claude_project_id: string`

      Tagged ID of the project the sync source belongs to.

    - `claude_project_sync_source_id: string`

      Tagged ID of the per-project sync source that was updated.

    - `provider: string`

      The external provider backing the sync source, e.g. `github`, `google_drive`, `outline`, `slack`, `salesforce`, `google_calendar`, `gmail`, `asana`, or `mcp_resources`.

    - `id: optional string`

      Unique identifier for the activity e.g. 'activity_abcd1234'

    - `config_changed: optional boolean or null`

      Whether the update changed the stored sync-source configuration, including sync settings such as path filters. False for a re-sync or a metadata-only refresh of the same resource.

    - `created_at: optional string`

      When this activity occurred.

      format: date-time

    - `organization_id: optional string or null`

      Organization ID this activity is associated with

    - `organization_uuid: optional string or null`

      Organization UUID where the activity occurred. Null when the activity is not tied to an organization (for example, login and logout events or calls to the Compliance API).

    - `resource_descriptor: optional string or null`

      A short provider-specific identifier for the external resource after the update, e.g. `owner/repo` for GitHub or a file ID for Google Drive.

  - `ClaudeProjectTagKeyCreated object`

    A tag key for Claude projects, such as a cost code, was created.

    - `type: optional "claude_project_tag_key_created"`

      default: claude_project_tag_key_created

    - `actor: APIActor or UserActor or UnauthenticatedUserActor or 9 more`

      - `APIActor object`

        - `type: optional "api_actor"`

          default: api_actor

        - `api_key_id: string`

        - `ip_address: string`

        - `user_agent: string`

      - `UserActor object`

        - `type: optional "user_actor"`

          default: user_actor

        - `email_address: string`

          format: email

        - `ip_address: string`

        - `user_agent: string`

        - `user_id: string`

      - `UnauthenticatedUserActor object`

        - `type: optional "unauthenticated_user_actor"`

          default: unauthenticated_user_actor

        - `ip_address: string`

        - `user_agent: string`

        - `unauthenticated_email_address: optional string or null`

          format: email

      - `AnthropicActor object`

        - `type: optional "anthropic_actor"`

          default: anthropic_actor

        - `email_address: optional string or null`

          format: email

      - `SystemActor object`

        Automated background processing performed by Anthropic systems, acting
        without a user or customer credential.

        - `type: optional "system_actor"`

          default: system_actor

        - `service: optional string or null`

          Name of the automated process that performed the action, when known.

      - `AgentActor object`

        An agent acting under its own identity rather than a user's.

        - `type: optional "agent_actor"`

          default: agent_actor

        - `agent_id: string`

          The agent's ID, such as "cagt_01HX...".

      - `AdminAPIKeyActor object`

        - `type: optional "admin_api_key_actor"`

          default: admin_api_key_actor

        - `admin_api_key_id: string`

        - `ip_address: string`

        - `user_agent: string`

      - `ServiceAccountActor object`

        - `type: optional "service_account_actor"`

          default: service_account_actor

        - `ip_address: string`

        - `service_account_id: string`

        - `user_agent: string`

      - `ScimDirectorySyncActor object`

        - `type: optional "scim_directory_sync_actor"`

          default: scim_directory_sync_actor

        - `directory_id: string`

        - `workos_event_id: string`

        - `idp_connection_type: optional string or null`

      - `FederatedIdentityActor object`

        A federated external workload authenticated via a verified OIDC token.

        Carries the verified issuer, subject, and audience claims from the
        presented JWT.

        - `type: optional "federated_identity_actor"`

          default: federated_identity_actor

        - `issuer: string`

        - `subject: string`

        - `audience: optional array of string`

        - `ip_address: optional string or null`

        - `user_agent: optional string or null`

      - `FederatedActor object`

        An external identity asserted by a trusted provider — a cloud-provider
        gateway or a customer-registered federation issuer — acting without an
        Anthropic-provisioned account or service account.

        - `type: optional "federated_actor"`

          default: federated_actor

        - `provider: Aws or Azure or Gcp or Oidc`

          - `Aws object`

            Asserting party: the AWS account the organization is bound to.

            - `type: optional "aws"`

              default: aws

            - `account_id: string`

            - `signed_principal: string`

              The AWS-signed ARN of the IAM principal that requested the token.

          - `Azure object`

            Asserting party: the Azure subscription the organization is bound to.

            - `type: optional "azure"`

              default: azure

            - `subscription_id: string`

          - `Gcp object`

            Asserting party: the GCP project the organization is bound to.

            - `type: optional "gcp"`

              default: gcp

            - `project_number: string`

          - `Oidc object`

            Asserting party: a customer-registered OIDC federation issuer.

            - `type: optional "oidc"`

              default: oidc

            - `issuer: optional string or null`

              The federation issuer's URL. Null when the presented credential failed verification.

        - `ip_address: optional string or null`

        - `subject: optional string or null`

          The provider's verified identifier for the caller; its form depends on the provider.

        - `user_agent: optional string or null`

      - `AttestedDeviceActor object`

        An attested mobile device authenticated via Apple App Attest.

        - `type: optional "attested_device_actor"`

          default: attested_device_actor

        - `external_client_id: string`

        - `kid_hash: string`

        - `ip_address: optional string or null`

        - `user_agent: optional string or null`

    - `claude_project_tag_key_id: string`

      Tagged ID of the tag key, e.g. "tkey_01Ab...".

    - `id: optional string`

      Unique identifier for the activity e.g. 'activity_abcd1234'

    - `created_at: optional string`

      When this activity occurred.

      format: date-time

    - `organization_id: optional string or null`

      Organization ID this activity is associated with

    - `organization_uuid: optional string or null`

      Organization UUID where the activity occurred. Null when the activity is not tied to an organization (for example, login and logout events or calls to the Compliance API).

  - `ClaudeProjectTagKeyUpdated object`

    A tag key for Claude projects was archived or made active again, its setting for asking for a value on new projects or for allowing or requiring the key on chats and sessions was changed, or it was switched between accepting any value and accepting only values from its list.

    - `type: optional "claude_project_tag_key_updated"`

      default: claude_project_tag_key_updated

    - `action: "allow_on_chats_and_sessions_updated" or "allowed_values_changed" or "archived" or 4 more`

      What changed: "archived" (the key can no longer be given a new value on a project, and projects keep the value they have), "unarchived" (the archived key is active again), "prompt_on_new_projects_updated" (the setting for asking for a value on new projects was changed), "allow_on_chats_and_sessions_updated" (the setting for allowing the key on chats and sessions was changed), "require_on_chats_and_sessions_updated" (the setting for requiring the key on chats and sessions was changed) or "allowed_values_changed" (the key was switched between accepting any value and accepting only values from its list).

      - `"allow_on_chats_and_sessions_updated"`

      - `"allowed_values_changed"`

      - `"archived"`

      - `"prompt_on_new_projects_updated"`

      - `"require_on_chats_and_sessions_updated"`

      - `"unarchived"`

      - `"unspecified"`

    - `actor: APIActor or UserActor or UnauthenticatedUserActor or 9 more`

      - `APIActor object`

        - `type: optional "api_actor"`

          default: api_actor

        - `api_key_id: string`

        - `ip_address: string`

        - `user_agent: string`

      - `UserActor object`

        - `type: optional "user_actor"`

          default: user_actor

        - `email_address: string`

          format: email

        - `ip_address: string`

        - `user_agent: string`

        - `user_id: string`

      - `UnauthenticatedUserActor object`

        - `type: optional "unauthenticated_user_actor"`

          default: unauthenticated_user_actor

        - `ip_address: string`

        - `user_agent: string`

        - `unauthenticated_email_address: optional string or null`

          format: email

      - `AnthropicActor object`

        - `type: optional "anthropic_actor"`

          default: anthropic_actor

        - `email_address: optional string or null`

          format: email

      - `SystemActor object`

        Automated background processing performed by Anthropic systems, acting
        without a user or customer credential.

        - `type: optional "system_actor"`

          default: system_actor

        - `service: optional string or null`

          Name of the automated process that performed the action, when known.

      - `AgentActor object`

        An agent acting under its own identity rather than a user's.

        - `type: optional "agent_actor"`

          default: agent_actor

        - `agent_id: string`

          The agent's ID, such as "cagt_01HX...".

      - `AdminAPIKeyActor object`

        - `type: optional "admin_api_key_actor"`

          default: admin_api_key_actor

        - `admin_api_key_id: string`

        - `ip_address: string`

        - `user_agent: string`

      - `ServiceAccountActor object`

        - `type: optional "service_account_actor"`

          default: service_account_actor

        - `ip_address: string`

        - `service_account_id: string`

        - `user_agent: string`

      - `ScimDirectorySyncActor object`

        - `type: optional "scim_directory_sync_actor"`

          default: scim_directory_sync_actor

        - `directory_id: string`

        - `workos_event_id: string`

        - `idp_connection_type: optional string or null`

      - `FederatedIdentityActor object`

        A federated external workload authenticated via a verified OIDC token.

        Carries the verified issuer, subject, and audience claims from the
        presented JWT.

        - `type: optional "federated_identity_actor"`

          default: federated_identity_actor

        - `issuer: string`

        - `subject: string`

        - `audience: optional array of string`

        - `ip_address: optional string or null`

        - `user_agent: optional string or null`

      - `FederatedActor object`

        An external identity asserted by a trusted provider — a cloud-provider
        gateway or a customer-registered federation issuer — acting without an
        Anthropic-provisioned account or service account.

        - `type: optional "federated_actor"`

          default: federated_actor

        - `provider: Aws or Azure or Gcp or Oidc`

          - `Aws object`

            Asserting party: the AWS account the organization is bound to.

            - `type: optional "aws"`

              default: aws

            - `account_id: string`

            - `signed_principal: string`

              The AWS-signed ARN of the IAM principal that requested the token.

          - `Azure object`

            Asserting party: the Azure subscription the organization is bound to.

            - `type: optional "azure"`

              default: azure

            - `subscription_id: string`

          - `Gcp object`

            Asserting party: the GCP project the organization is bound to.

            - `type: optional "gcp"`

              default: gcp

            - `project_number: string`

          - `Oidc object`

            Asserting party: a customer-registered OIDC federation issuer.

            - `type: optional "oidc"`

              default: oidc

            - `issuer: optional string or null`

              The federation issuer's URL. Null when the presented credential failed verification.

        - `ip_address: optional string or null`

        - `subject: optional string or null`

          The provider's verified identifier for the caller; its form depends on the provider.

        - `user_agent: optional string or null`

      - `AttestedDeviceActor object`

        An attested mobile device authenticated via Apple App Attest.

        - `type: optional "attested_device_actor"`

          default: attested_device_actor

        - `external_client_id: string`

        - `kid_hash: string`

        - `ip_address: optional string or null`

        - `user_agent: optional string or null`

    - `claude_project_tag_key_id: string`

      Tagged ID of the tag key, e.g. "tkey_01Ab...".

    - `id: optional string`

      Unique identifier for the activity e.g. 'activity_abcd1234'

    - `allow_on_chats_and_sessions: optional boolean or null`

      True when people can now put this key on chats and sessions; null unless action is "allow_on_chats_and_sessions_updated".

    - `allowed_values_type: optional "any" or "list" or "unspecified" or null`

      Which values the key accepts after the change: "any" (a value need not be on the key's list) or "list" (only values from the key's list); present only when action is "allowed_values_changed".

      - `"any"`

      - `"list"`

      - `"unspecified"`

    - `created_at: optional string`

      When this activity occurred.

      format: date-time

    - `organization_id: optional string or null`

      Organization ID this activity is associated with

    - `organization_uuid: optional string or null`

      Organization UUID where the activity occurred. Null when the activity is not tied to an organization (for example, login and logout events or calls to the Compliance API).

    - `prompt_on_new_projects: optional boolean or null`

      True when someone creating a project is now asked for a value for this key; present only when action is "prompt_on_new_projects_updated" or "unarchived".

    - `require_on_chats_and_sessions: optional boolean or null`

      True when an admin now requires this key on chats and sessions; null unless action is "require_on_chats_and_sessions_updated".

  - `ClaudeProjectTagKeyValuesUpdated object`

    Values were added to, put back on or archived from the list of values a tag key for Claude projects accepts.

    - `type: optional "claude_project_tag_key_values_updated"`

      default: claude_project_tag_key_values_updated

    - `actor: APIActor or UserActor or UnauthenticatedUserActor or 9 more`

      - `APIActor object`

        - `type: optional "api_actor"`

          default: api_actor

        - `api_key_id: string`

        - `ip_address: string`

        - `user_agent: string`

      - `UserActor object`

        - `type: optional "user_actor"`

          default: user_actor

        - `email_address: string`

          format: email

        - `ip_address: string`

        - `user_agent: string`

        - `user_id: string`

      - `UnauthenticatedUserActor object`

        - `type: optional "unauthenticated_user_actor"`

          default: unauthenticated_user_actor

        - `ip_address: string`

        - `user_agent: string`

        - `unauthenticated_email_address: optional string or null`

          format: email

      - `AnthropicActor object`

        - `type: optional "anthropic_actor"`

          default: anthropic_actor

        - `email_address: optional string or null`

          format: email

      - `SystemActor object`

        Automated background processing performed by Anthropic systems, acting
        without a user or customer credential.

        - `type: optional "system_actor"`

          default: system_actor

        - `service: optional string or null`

          Name of the automated process that performed the action, when known.

      - `AgentActor object`

        An agent acting under its own identity rather than a user's.

        - `type: optional "agent_actor"`

          default: agent_actor

        - `agent_id: string`

          The agent's ID, such as "cagt_01HX...".

      - `AdminAPIKeyActor object`

        - `type: optional "admin_api_key_actor"`

          default: admin_api_key_actor

        - `admin_api_key_id: string`

        - `ip_address: string`

        - `user_agent: string`

      - `ServiceAccountActor object`

        - `type: optional "service_account_actor"`

          default: service_account_actor

        - `ip_address: string`

        - `service_account_id: string`

        - `user_agent: string`

      - `ScimDirectorySyncActor object`

        - `type: optional "scim_directory_sync_actor"`

          default: scim_directory_sync_actor

        - `directory_id: string`

        - `workos_event_id: string`

        - `idp_connection_type: optional string or null`

      - `FederatedIdentityActor object`

        A federated external workload authenticated via a verified OIDC token.

        Carries the verified issuer, subject, and audience claims from the
        presented JWT.

        - `type: optional "federated_identity_actor"`

          default: federated_identity_actor

        - `issuer: string`

        - `subject: string`

        - `audience: optional array of string`

        - `ip_address: optional string or null`

        - `user_agent: optional string or null`

      - `FederatedActor object`

        An external identity asserted by a trusted provider — a cloud-provider
        gateway or a customer-registered federation issuer — acting without an
        Anthropic-provisioned account or service account.

        - `type: optional "federated_actor"`

          default: federated_actor

        - `provider: Aws or Azure or Gcp or Oidc`

          - `Aws object`

            Asserting party: the AWS account the organization is bound to.

            - `type: optional "aws"`

              default: aws

            - `account_id: string`

            - `signed_principal: string`

              The AWS-signed ARN of the IAM principal that requested the token.

          - `Azure object`

            Asserting party: the Azure subscription the organization is bound to.

            - `type: optional "azure"`

              default: azure

            - `subscription_id: string`

          - `Gcp object`

            Asserting party: the GCP project the organization is bound to.

            - `type: optional "gcp"`

              default: gcp

            - `project_number: string`

          - `Oidc object`

            Asserting party: a customer-registered OIDC federation issuer.

            - `type: optional "oidc"`

              default: oidc

            - `issuer: optional string or null`

              The federation issuer's URL. Null when the presented credential failed verification.

        - `ip_address: optional string or null`

        - `subject: optional string or null`

          The provider's verified identifier for the caller; its form depends on the provider.

        - `user_agent: optional string or null`

      - `AttestedDeviceActor object`

        An attested mobile device authenticated via Apple App Attest.

        - `type: optional "attested_device_actor"`

          default: attested_device_actor

        - `external_client_id: string`

        - `kid_hash: string`

        - `ip_address: optional string or null`

        - `user_agent: optional string or null`

    - `added_count: number`

      Number of values added to the list.

    - `archived_count: number`

      Number of values archived from the list.

    - `claude_project_tag_key_id: string`

      Tagged ID of the tag key whose list changed, e.g. "tkey_01Ab...".

    - `unarchived_count: number`

      Number of archived values put back on the list.

    - `id: optional string`

      Unique identifier for the activity e.g. 'activity_abcd1234'

    - `created_at: optional string`

      When this activity occurred.

      format: date-time

    - `organization_id: optional string or null`

      Organization ID this activity is associated with

    - `organization_uuid: optional string or null`

      Organization UUID where the activity occurred. Null when the activity is not tied to an organization (for example, login and logout events or calls to the Compliance API).

  - `ClaudeProjectTagsUpdated object`

    The tags on a Claude project were changed: a value was set or changed for some tag keys, or removed for others.

    - `type: optional "claude_project_tags_updated"`

      default: claude_project_tags_updated

    - `actor: APIActor or UserActor or UnauthenticatedUserActor or 9 more`

      - `APIActor object`

        - `type: optional "api_actor"`

          default: api_actor

        - `api_key_id: string`

        - `ip_address: string`

        - `user_agent: string`

      - `UserActor object`

        - `type: optional "user_actor"`

          default: user_actor

        - `email_address: string`

          format: email

        - `ip_address: string`

        - `user_agent: string`

        - `user_id: string`

      - `UnauthenticatedUserActor object`

        - `type: optional "unauthenticated_user_actor"`

          default: unauthenticated_user_actor

        - `ip_address: string`

        - `user_agent: string`

        - `unauthenticated_email_address: optional string or null`

          format: email

      - `AnthropicActor object`

        - `type: optional "anthropic_actor"`

          default: anthropic_actor

        - `email_address: optional string or null`

          format: email

      - `SystemActor object`

        Automated background processing performed by Anthropic systems, acting
        without a user or customer credential.

        - `type: optional "system_actor"`

          default: system_actor

        - `service: optional string or null`

          Name of the automated process that performed the action, when known.

      - `AgentActor object`

        An agent acting under its own identity rather than a user's.

        - `type: optional "agent_actor"`

          default: agent_actor

        - `agent_id: string`

          The agent's ID, such as "cagt_01HX...".

      - `AdminAPIKeyActor object`

        - `type: optional "admin_api_key_actor"`

          default: admin_api_key_actor

        - `admin_api_key_id: string`

        - `ip_address: string`

        - `user_agent: string`

      - `ServiceAccountActor object`

        - `type: optional "service_account_actor"`

          default: service_account_actor

        - `ip_address: string`

        - `service_account_id: string`

        - `user_agent: string`

      - `ScimDirectorySyncActor object`

        - `type: optional "scim_directory_sync_actor"`

          default: scim_directory_sync_actor

        - `directory_id: string`

        - `workos_event_id: string`

        - `idp_connection_type: optional string or null`

      - `FederatedIdentityActor object`

        A federated external workload authenticated via a verified OIDC token.

        Carries the verified issuer, subject, and audience claims from the
        presented JWT.

        - `type: optional "federated_identity_actor"`

          default: federated_identity_actor

        - `issuer: string`

        - `subject: string`

        - `audience: optional array of string`

        - `ip_address: optional string or null`

        - `user_agent: optional string or null`

      - `FederatedActor object`

        An external identity asserted by a trusted provider — a cloud-provider
        gateway or a customer-registered federation issuer — acting without an
        Anthropic-provisioned account or service account.

        - `type: optional "federated_actor"`

          default: federated_actor

        - `provider: Aws or Azure or Gcp or Oidc`

          - `Aws object`

            Asserting party: the AWS account the organization is bound to.

            - `type: optional "aws"`

              default: aws

            - `account_id: string`

            - `signed_principal: string`

              The AWS-signed ARN of the IAM principal that requested the token.

          - `Azure object`

            Asserting party: the Azure subscription the organization is bound to.

            - `type: optional "azure"`

              default: azure

            - `subscription_id: string`

          - `Gcp object`

            Asserting party: the GCP project the organization is bound to.

            - `type: optional "gcp"`

              default: gcp

            - `project_number: string`

          - `Oidc object`

            Asserting party: a customer-registered OIDC federation issuer.

            - `type: optional "oidc"`

              default: oidc

            - `issuer: optional string or null`

              The federation issuer's URL. Null when the presented credential failed verification.

        - `ip_address: optional string or null`

        - `subject: optional string or null`

          The provider's verified identifier for the caller; its form depends on the provider.

        - `user_agent: optional string or null`

      - `AttestedDeviceActor object`

        An attested mobile device authenticated via Apple App Attest.

        - `type: optional "attested_device_actor"`

          default: attested_device_actor

        - `external_client_id: string`

        - `kid_hash: string`

        - `ip_address: optional string or null`

        - `user_agent: optional string or null`

    - `claude_project_id: string`

      Tagged ID of the project.

    - `id: optional string`

      Unique identifier for the activity e.g. 'activity_abcd1234'

    - `created_at: optional string`

      When this activity occurred.

      format: date-time

    - `organization_id: optional string or null`

      Organization ID this activity is associated with

    - `organization_uuid: optional string or null`

      Organization UUID where the activity occurred. Null when the activity is not tied to an organization (for example, login and logout events or calls to the Compliance API).

    - `removed_claude_project_tag_key_ids: optional array of string`

      Tagged IDs of the tag keys whose value was removed from the project.

    - `set_claude_project_tag_key_ids: optional array of string`

      Tagged IDs of the tag keys whose value on the project was set or changed.

  - `ClaudePublishedArtifactRestored object`

    A published artifact that Anthropic had unpublished was made available again by Anthropic, reversing any `claude_published_artifact_deleted` activity recorded for it.

    - `type: optional "claude_published_artifact_restored"`

      default: claude_published_artifact_restored

    - `actor: APIActor or UserActor or UnauthenticatedUserActor or 9 more`

      - `APIActor object`

        - `type: optional "api_actor"`

          default: api_actor

        - `api_key_id: string`

        - `ip_address: string`

        - `user_agent: string`

      - `UserActor object`

        - `type: optional "user_actor"`

          default: user_actor

        - `email_address: string`

          format: email

        - `ip_address: string`

        - `user_agent: string`

        - `user_id: string`

      - `UnauthenticatedUserActor object`

        - `type: optional "unauthenticated_user_actor"`

          default: unauthenticated_user_actor

        - `ip_address: string`

        - `user_agent: string`

        - `unauthenticated_email_address: optional string or null`

          format: email

      - `AnthropicActor object`

        - `type: optional "anthropic_actor"`

          default: anthropic_actor

        - `email_address: optional string or null`

          format: email

      - `SystemActor object`

        Automated background processing performed by Anthropic systems, acting
        without a user or customer credential.

        - `type: optional "system_actor"`

          default: system_actor

        - `service: optional string or null`

          Name of the automated process that performed the action, when known.

      - `AgentActor object`

        An agent acting under its own identity rather than a user's.

        - `type: optional "agent_actor"`

          default: agent_actor

        - `agent_id: string`

          The agent's ID, such as "cagt_01HX...".

      - `AdminAPIKeyActor object`

        - `type: optional "admin_api_key_actor"`

          default: admin_api_key_actor

        - `admin_api_key_id: string`

        - `ip_address: string`

        - `user_agent: string`

      - `ServiceAccountActor object`

        - `type: optional "service_account_actor"`

          default: service_account_actor

        - `ip_address: string`

        - `service_account_id: string`

        - `user_agent: string`

      - `ScimDirectorySyncActor object`

        - `type: optional "scim_directory_sync_actor"`

          default: scim_directory_sync_actor

        - `directory_id: string`

        - `workos_event_id: string`

        - `idp_connection_type: optional string or null`

      - `FederatedIdentityActor object`

        A federated external workload authenticated via a verified OIDC token.

        Carries the verified issuer, subject, and audience claims from the
        presented JWT.

        - `type: optional "federated_identity_actor"`

          default: federated_identity_actor

        - `issuer: string`

        - `subject: string`

        - `audience: optional array of string`

        - `ip_address: optional string or null`

        - `user_agent: optional string or null`

      - `FederatedActor object`

        An external identity asserted by a trusted provider — a cloud-provider
        gateway or a customer-registered federation issuer — acting without an
        Anthropic-provisioned account or service account.

        - `type: optional "federated_actor"`

          default: federated_actor

        - `provider: Aws or Azure or Gcp or Oidc`

          - `Aws object`

            Asserting party: the AWS account the organization is bound to.

            - `type: optional "aws"`

              default: aws

            - `account_id: string`

            - `signed_principal: string`

              The AWS-signed ARN of the IAM principal that requested the token.

          - `Azure object`

            Asserting party: the Azure subscription the organization is bound to.

            - `type: optional "azure"`

              default: azure

            - `subscription_id: string`

          - `Gcp object`

            Asserting party: the GCP project the organization is bound to.

            - `type: optional "gcp"`

              default: gcp

            - `project_number: string`

          - `Oidc object`

            Asserting party: a customer-registered OIDC federation issuer.

            - `type: optional "oidc"`

              default: oidc

            - `issuer: optional string or null`

              The federation issuer's URL. Null when the presented credential failed verification.

        - `ip_address: optional string or null`

        - `subject: optional string or null`

          The provider's verified identifier for the caller; its form depends on the provider.

        - `user_agent: optional string or null`

      - `AttestedDeviceActor object`

        An attested mobile device authenticated via Apple App Attest.

        - `type: optional "attested_device_actor"`

          default: attested_device_actor

        - `external_client_id: string`

        - `kid_hash: string`

        - `ip_address: optional string or null`

        - `user_agent: optional string or null`

    - `claude_published_artifact_id: string`

      The published artifact's identifier.

    - `id: optional string`

      Unique identifier for the activity e.g. 'activity_abcd1234'

    - `created_at: optional string`

      When this activity occurred.

      format: date-time

    - `organization_id: optional string or null`

      Organization ID this activity is associated with

    - `organization_uuid: optional string or null`

      Organization UUID where the activity occurred. Null when the activity is not tied to an organization (for example, login and logout events or calls to the Compliance API).

  - `ClaudeSecurityAccessTokenCreated object`

    A user created a personal access token for the Claude Security API.

    - `type: optional "claude_security_access_token_created"`

      default: claude_security_access_token_created

    - `actor: APIActor or UserActor or UnauthenticatedUserActor or 9 more`

      - `APIActor object`

        - `type: optional "api_actor"`

          default: api_actor

        - `api_key_id: string`

        - `ip_address: string`

        - `user_agent: string`

      - `UserActor object`

        - `type: optional "user_actor"`

          default: user_actor

        - `email_address: string`

          format: email

        - `ip_address: string`

        - `user_agent: string`

        - `user_id: string`

      - `UnauthenticatedUserActor object`

        - `type: optional "unauthenticated_user_actor"`

          default: unauthenticated_user_actor

        - `ip_address: string`

        - `user_agent: string`

        - `unauthenticated_email_address: optional string or null`

          format: email

      - `AnthropicActor object`

        - `type: optional "anthropic_actor"`

          default: anthropic_actor

        - `email_address: optional string or null`

          format: email

      - `SystemActor object`

        Automated background processing performed by Anthropic systems, acting
        without a user or customer credential.

        - `type: optional "system_actor"`

          default: system_actor

        - `service: optional string or null`

          Name of the automated process that performed the action, when known.

      - `AgentActor object`

        An agent acting under its own identity rather than a user's.

        - `type: optional "agent_actor"`

          default: agent_actor

        - `agent_id: string`

          The agent's ID, such as "cagt_01HX...".

      - `AdminAPIKeyActor object`

        - `type: optional "admin_api_key_actor"`

          default: admin_api_key_actor

        - `admin_api_key_id: string`

        - `ip_address: string`

        - `user_agent: string`

      - `ServiceAccountActor object`

        - `type: optional "service_account_actor"`

          default: service_account_actor

        - `ip_address: string`

        - `service_account_id: string`

        - `user_agent: string`

      - `ScimDirectorySyncActor object`

        - `type: optional "scim_directory_sync_actor"`

          default: scim_directory_sync_actor

        - `directory_id: string`

        - `workos_event_id: string`

        - `idp_connection_type: optional string or null`

      - `FederatedIdentityActor object`

        A federated external workload authenticated via a verified OIDC token.

        Carries the verified issuer, subject, and audience claims from the
        presented JWT.

        - `type: optional "federated_identity_actor"`

          default: federated_identity_actor

        - `issuer: string`

        - `subject: string`

        - `audience: optional array of string`

        - `ip_address: optional string or null`

        - `user_agent: optional string or null`

      - `FederatedActor object`

        An external identity asserted by a trusted provider — a cloud-provider
        gateway or a customer-registered federation issuer — acting without an
        Anthropic-provisioned account or service account.

        - `type: optional "federated_actor"`

          default: federated_actor

        - `provider: Aws or Azure or Gcp or Oidc`

          - `Aws object`

            Asserting party: the AWS account the organization is bound to.

            - `type: optional "aws"`

              default: aws

            - `account_id: string`

            - `signed_principal: string`

              The AWS-signed ARN of the IAM principal that requested the token.

          - `Azure object`

            Asserting party: the Azure subscription the organization is bound to.

            - `type: optional "azure"`

              default: azure

            - `subscription_id: string`

          - `Gcp object`

            Asserting party: the GCP project the organization is bound to.

            - `type: optional "gcp"`

              default: gcp

            - `project_number: string`

          - `Oidc object`

            Asserting party: a customer-registered OIDC federation issuer.

            - `type: optional "oidc"`

              default: oidc

            - `issuer: optional string or null`

              The federation issuer's URL. Null when the presented credential failed verification.

        - `ip_address: optional string or null`

        - `subject: optional string or null`

          The provider's verified identifier for the caller; its form depends on the provider.

        - `user_agent: optional string or null`

      - `AttestedDeviceActor object`

        An attested mobile device authenticated via Apple App Attest.

        - `type: optional "attested_device_actor"`

          default: attested_device_actor

        - `external_client_id: string`

        - `kid_hash: string`

        - `ip_address: optional string or null`

        - `user_agent: optional string or null`

    - `token_id: string`

      Tagged ID of the created token, e.g. "sctk_...". The token itself is never recorded.

    - `id: optional string`

      Unique identifier for the activity e.g. 'activity_abcd1234'

    - `created_at: optional string`

      When this activity occurred.

      format: date-time

    - `expires_at: optional string or null`

      When the token expires.

      format: date-time

    - `organization_id: optional string or null`

      Organization ID this activity is associated with

    - `organization_uuid: optional string or null`

      Organization UUID where the activity occurred. Null when the activity is not tied to an organization (for example, login and logout events or calls to the Compliance API).

  - `ClaudeSecurityAccessTokenRevoked object`

    A user revoked one of their personal access tokens for the Claude Security API. Some revocations are not recorded, such as those made outside Claude Security.

    - `type: optional "claude_security_access_token_revoked"`

      default: claude_security_access_token_revoked

    - `actor: APIActor or UserActor or UnauthenticatedUserActor or 9 more`

      - `APIActor object`

        - `type: optional "api_actor"`

          default: api_actor

        - `api_key_id: string`

        - `ip_address: string`

        - `user_agent: string`

      - `UserActor object`

        - `type: optional "user_actor"`

          default: user_actor

        - `email_address: string`

          format: email

        - `ip_address: string`

        - `user_agent: string`

        - `user_id: string`

      - `UnauthenticatedUserActor object`

        - `type: optional "unauthenticated_user_actor"`

          default: unauthenticated_user_actor

        - `ip_address: string`

        - `user_agent: string`

        - `unauthenticated_email_address: optional string or null`

          format: email

      - `AnthropicActor object`

        - `type: optional "anthropic_actor"`

          default: anthropic_actor

        - `email_address: optional string or null`

          format: email

      - `SystemActor object`

        Automated background processing performed by Anthropic systems, acting
        without a user or customer credential.

        - `type: optional "system_actor"`

          default: system_actor

        - `service: optional string or null`

          Name of the automated process that performed the action, when known.

      - `AgentActor object`

        An agent acting under its own identity rather than a user's.

        - `type: optional "agent_actor"`

          default: agent_actor

        - `agent_id: string`

          The agent's ID, such as "cagt_01HX...".

      - `AdminAPIKeyActor object`

        - `type: optional "admin_api_key_actor"`

          default: admin_api_key_actor

        - `admin_api_key_id: string`

        - `ip_address: string`

        - `user_agent: string`

      - `ServiceAccountActor object`

        - `type: optional "service_account_actor"`

          default: service_account_actor

        - `ip_address: string`

        - `service_account_id: string`

        - `user_agent: string`

      - `ScimDirectorySyncActor object`

        - `type: optional "scim_directory_sync_actor"`

          default: scim_directory_sync_actor

        - `directory_id: string`

        - `workos_event_id: string`

        - `idp_connection_type: optional string or null`

      - `FederatedIdentityActor object`

        A federated external workload authenticated via a verified OIDC token.

        Carries the verified issuer, subject, and audience claims from the
        presented JWT.

        - `type: optional "federated_identity_actor"`

          default: federated_identity_actor

        - `issuer: string`

        - `subject: string`

        - `audience: optional array of string`

        - `ip_address: optional string or null`

        - `user_agent: optional string or null`

      - `FederatedActor object`

        An external identity asserted by a trusted provider — a cloud-provider
        gateway or a customer-registered federation issuer — acting without an
        Anthropic-provisioned account or service account.

        - `type: optional "federated_actor"`

          default: federated_actor

        - `provider: Aws or Azure or Gcp or Oidc`

          - `Aws object`

            Asserting party: the AWS account the organization is bound to.

            - `type: optional "aws"`

              default: aws

            - `account_id: string`

            - `signed_principal: string`

              The AWS-signed ARN of the IAM principal that requested the token.

          - `Azure object`

            Asserting party: the Azure subscription the organization is bound to.

            - `type: optional "azure"`

              default: azure

            - `subscription_id: string`

          - `Gcp object`

            Asserting party: the GCP project the organization is bound to.

            - `type: optional "gcp"`

              default: gcp

            - `project_number: string`

          - `Oidc object`

            Asserting party: a customer-registered OIDC federation issuer.

            - `type: optional "oidc"`

              default: oidc

            - `issuer: optional string or null`

              The federation issuer's URL. Null when the presented credential failed verification.

        - `ip_address: optional string or null`

        - `subject: optional string or null`

          The provider's verified identifier for the caller; its form depends on the provider.

        - `user_agent: optional string or null`

      - `AttestedDeviceActor object`

        An attested mobile device authenticated via Apple App Attest.

        - `type: optional "attested_device_actor"`

          default: attested_device_actor

        - `external_client_id: string`

        - `kid_hash: string`

        - `ip_address: optional string or null`

        - `user_agent: optional string or null`

    - `token_id: string`

      Tagged ID of the revoked token, e.g. "sctk_...".

    - `id: optional string`

      Unique identifier for the activity e.g. 'activity_abcd1234'

    - `created_at: optional string`

      When this activity occurred.

      format: date-time

    - `organization_id: optional string or null`

      Organization ID this activity is associated with

    - `organization_uuid: optional string or null`

      Organization UUID where the activity occurred. Null when the activity is not tied to an organization (for example, login and logout events or calls to the Compliance API).

  - `ClaudeSecurityFindingDeleted object`

    A Claude Security finding was permanently deleted by a user.

    - `type: optional "claude_security_finding_deleted"`

      default: claude_security_finding_deleted

    - `actor: APIActor or UserActor or UnauthenticatedUserActor or 9 more`

      - `APIActor object`

        - `type: optional "api_actor"`

          default: api_actor

        - `api_key_id: string`

        - `ip_address: string`

        - `user_agent: string`

      - `UserActor object`

        - `type: optional "user_actor"`

          default: user_actor

        - `email_address: string`

          format: email

        - `ip_address: string`

        - `user_agent: string`

        - `user_id: string`

      - `UnauthenticatedUserActor object`

        - `type: optional "unauthenticated_user_actor"`

          default: unauthenticated_user_actor

        - `ip_address: string`

        - `user_agent: string`

        - `unauthenticated_email_address: optional string or null`

          format: email

      - `AnthropicActor object`

        - `type: optional "anthropic_actor"`

          default: anthropic_actor

        - `email_address: optional string or null`

          format: email

      - `SystemActor object`

        Automated background processing performed by Anthropic systems, acting
        without a user or customer credential.

        - `type: optional "system_actor"`

          default: system_actor

        - `service: optional string or null`

          Name of the automated process that performed the action, when known.

      - `AgentActor object`

        An agent acting under its own identity rather than a user's.

        - `type: optional "agent_actor"`

          default: agent_actor

        - `agent_id: string`

          The agent's ID, such as "cagt_01HX...".

      - `AdminAPIKeyActor object`

        - `type: optional "admin_api_key_actor"`

          default: admin_api_key_actor

        - `admin_api_key_id: string`

        - `ip_address: string`

        - `user_agent: string`

      - `ServiceAccountActor object`

        - `type: optional "service_account_actor"`

          default: service_account_actor

        - `ip_address: string`

        - `service_account_id: string`

        - `user_agent: string`

      - `ScimDirectorySyncActor object`

        - `type: optional "scim_directory_sync_actor"`

          default: scim_directory_sync_actor

        - `directory_id: string`

        - `workos_event_id: string`

        - `idp_connection_type: optional string or null`

      - `FederatedIdentityActor object`

        A federated external workload authenticated via a verified OIDC token.

        Carries the verified issuer, subject, and audience claims from the
        presented JWT.

        - `type: optional "federated_identity_actor"`

          default: federated_identity_actor

        - `issuer: string`

        - `subject: string`

        - `audience: optional array of string`

        - `ip_address: optional string or null`

        - `user_agent: optional string or null`

      - `FederatedActor object`

        An external identity asserted by a trusted provider — a cloud-provider
        gateway or a customer-registered federation issuer — acting without an
        Anthropic-provisioned account or service account.

        - `type: optional "federated_actor"`

          default: federated_actor

        - `provider: Aws or Azure or Gcp or Oidc`

          - `Aws object`

            Asserting party: the AWS account the organization is bound to.

            - `type: optional "aws"`

              default: aws

            - `account_id: string`

            - `signed_principal: string`

              The AWS-signed ARN of the IAM principal that requested the token.

          - `Azure object`

            Asserting party: the Azure subscription the organization is bound to.

            - `type: optional "azure"`

              default: azure

            - `subscription_id: string`

          - `Gcp object`

            Asserting party: the GCP project the organization is bound to.

            - `type: optional "gcp"`

              default: gcp

            - `project_number: string`

          - `Oidc object`

            Asserting party: a customer-registered OIDC federation issuer.

            - `type: optional "oidc"`

              default: oidc

            - `issuer: optional string or null`

              The federation issuer's URL. Null when the presented credential failed verification.

        - `ip_address: optional string or null`

        - `subject: optional string or null`

          The provider's verified identifier for the caller; its form depends on the provider.

        - `user_agent: optional string or null`

      - `AttestedDeviceActor object`

        An attested mobile device authenticated via Apple App Attest.

        - `type: optional "attested_device_actor"`

          default: attested_device_actor

        - `external_client_id: string`

        - `kid_hash: string`

        - `ip_address: optional string or null`

        - `user_agent: optional string or null`

    - `finding_id: string`

      The finding that was deleted, e.g. "find_...".

    - `scan_project_id: string`

      The scan project the finding belonged to, e.g. "spj_...".

    - `id: optional string`

      Unique identifier for the activity e.g. 'activity_abcd1234'

    - `access_via: optional "member" or "organization_admin" or "organization_capability" or 3 more or null`

      How the actor was authorized to make this change: "owner" (the scan project's owner), "member" (an individually added member), "organization_share" (the project is shared with the actor's organization), "organization_admin" (an administrator of the organization's security scanning), or "organization_capability" (one of the organization's all-projects capabilities, such as "Manage all projects", which apply to every project in their workspace). Absent when no project relationship was involved; events recorded before this field was introduced omit it.

      - `"member"`

      - `"organization_admin"`

      - `"organization_capability"`

      - `"organization_share"`

      - `"owner"`

      - `"unspecified"`

    - `created_at: optional string`

      When this activity occurred.

      format: date-time

    - `organization_id: optional string or null`

      Organization ID this activity is associated with

    - `organization_uuid: optional string or null`

      Organization UUID where the activity occurred. Null when the activity is not tied to an organization (for example, login and logout events or calls to the Compliance API).

  - `ClaudeSecurityFindingUpdated object`

    A Claude Security finding was resolved or reopened by a user, or by an automated Claude Security process (a system actor whose service field names the process).

    - `type: optional "claude_security_finding_updated"`

      default: claude_security_finding_updated

    - `action: "reopened" or "resolved" or "unspecified"`

      The state change applied to the finding.

      - `"reopened"`

      - `"resolved"`

      - `"unspecified"`

    - `actor: APIActor or UserActor or UnauthenticatedUserActor or 9 more`

      - `APIActor object`

        - `type: optional "api_actor"`

          default: api_actor

        - `api_key_id: string`

        - `ip_address: string`

        - `user_agent: string`

      - `UserActor object`

        - `type: optional "user_actor"`

          default: user_actor

        - `email_address: string`

          format: email

        - `ip_address: string`

        - `user_agent: string`

        - `user_id: string`

      - `UnauthenticatedUserActor object`

        - `type: optional "unauthenticated_user_actor"`

          default: unauthenticated_user_actor

        - `ip_address: string`

        - `user_agent: string`

        - `unauthenticated_email_address: optional string or null`

          format: email

      - `AnthropicActor object`

        - `type: optional "anthropic_actor"`

          default: anthropic_actor

        - `email_address: optional string or null`

          format: email

      - `SystemActor object`

        Automated background processing performed by Anthropic systems, acting
        without a user or customer credential.

        - `type: optional "system_actor"`

          default: system_actor

        - `service: optional string or null`

          Name of the automated process that performed the action, when known.

      - `AgentActor object`

        An agent acting under its own identity rather than a user's.

        - `type: optional "agent_actor"`

          default: agent_actor

        - `agent_id: string`

          The agent's ID, such as "cagt_01HX...".

      - `AdminAPIKeyActor object`

        - `type: optional "admin_api_key_actor"`

          default: admin_api_key_actor

        - `admin_api_key_id: string`

        - `ip_address: string`

        - `user_agent: string`

      - `ServiceAccountActor object`

        - `type: optional "service_account_actor"`

          default: service_account_actor

        - `ip_address: string`

        - `service_account_id: string`

        - `user_agent: string`

      - `ScimDirectorySyncActor object`

        - `type: optional "scim_directory_sync_actor"`

          default: scim_directory_sync_actor

        - `directory_id: string`

        - `workos_event_id: string`

        - `idp_connection_type: optional string or null`

      - `FederatedIdentityActor object`

        A federated external workload authenticated via a verified OIDC token.

        Carries the verified issuer, subject, and audience claims from the
        presented JWT.

        - `type: optional "federated_identity_actor"`

          default: federated_identity_actor

        - `issuer: string`

        - `subject: string`

        - `audience: optional array of string`

        - `ip_address: optional string or null`

        - `user_agent: optional string or null`

      - `FederatedActor object`

        An external identity asserted by a trusted provider — a cloud-provider
        gateway or a customer-registered federation issuer — acting without an
        Anthropic-provisioned account or service account.

        - `type: optional "federated_actor"`

          default: federated_actor

        - `provider: Aws or Azure or Gcp or Oidc`

          - `Aws object`

            Asserting party: the AWS account the organization is bound to.

            - `type: optional "aws"`

              default: aws

            - `account_id: string`

            - `signed_principal: string`

              The AWS-signed ARN of the IAM principal that requested the token.

          - `Azure object`

            Asserting party: the Azure subscription the organization is bound to.

            - `type: optional "azure"`

              default: azure

            - `subscription_id: string`

          - `Gcp object`

            Asserting party: the GCP project the organization is bound to.

            - `type: optional "gcp"`

              default: gcp

            - `project_number: string`

          - `Oidc object`

            Asserting party: a customer-registered OIDC federation issuer.

            - `type: optional "oidc"`

              default: oidc

            - `issuer: optional string or null`

              The federation issuer's URL. Null when the presented credential failed verification.

        - `ip_address: optional string or null`

        - `subject: optional string or null`

          The provider's verified identifier for the caller; its form depends on the provider.

        - `user_agent: optional string or null`

      - `AttestedDeviceActor object`

        An attested mobile device authenticated via Apple App Attest.

        - `type: optional "attested_device_actor"`

          default: attested_device_actor

        - `external_client_id: string`

        - `kid_hash: string`

        - `ip_address: optional string or null`

        - `user_agent: optional string or null`

    - `finding_id: string`

      The finding that was acted on, e.g. "find_...".

    - `scan_project_id: string`

      The scan project the finding belongs to, e.g. "spj_...".

    - `id: optional string`

      Unique identifier for the activity e.g. 'activity_abcd1234'

    - `access_via: optional "member" or "organization_admin" or "organization_capability" or 3 more or null`

      How the actor was authorized to make this change: "owner" (the scan project's owner), "member" (an individually added member), "organization_share" (the project is shared with the actor's organization), "organization_admin" (an administrator of the organization's security scanning), or "organization_capability" (one of the organization's all-projects capabilities, such as "Manage all projects", which apply to every project in their workspace). Absent when the change was made by an automated process, or when no project relationship was involved; events recorded before this field was introduced omit it.

      - `"member"`

      - `"organization_admin"`

      - `"organization_capability"`

      - `"organization_share"`

      - `"owner"`

      - `"unspecified"`

    - `created_at: optional string`

      When this activity occurred.

      format: date-time

    - `organization_id: optional string or null`

      Organization ID this activity is associated with

    - `organization_uuid: optional string or null`

      Organization UUID where the activity occurred. Null when the activity is not tied to an organization (for example, login and logout events or calls to the Compliance API).

    - `resolution_reason: optional string or null`

      The categorized reason the finding was resolved: "false_positive", "accepted_risk", "fixed", "duplicate", or "other". Set only when the action is "resolved".

  - `ClaudeSecurityKnowledgeDocumentCreated object`

    A knowledge document was created in a Claude Security scan project.

    - `type: optional "claude_security_knowledge_document_created"`

      default: claude_security_knowledge_document_created

    - `actor: APIActor or UserActor or UnauthenticatedUserActor or 9 more`

      - `APIActor object`

        - `type: optional "api_actor"`

          default: api_actor

        - `api_key_id: string`

        - `ip_address: string`

        - `user_agent: string`

      - `UserActor object`

        - `type: optional "user_actor"`

          default: user_actor

        - `email_address: string`

          format: email

        - `ip_address: string`

        - `user_agent: string`

        - `user_id: string`

      - `UnauthenticatedUserActor object`

        - `type: optional "unauthenticated_user_actor"`

          default: unauthenticated_user_actor

        - `ip_address: string`

        - `user_agent: string`

        - `unauthenticated_email_address: optional string or null`

          format: email

      - `AnthropicActor object`

        - `type: optional "anthropic_actor"`

          default: anthropic_actor

        - `email_address: optional string or null`

          format: email

      - `SystemActor object`

        Automated background processing performed by Anthropic systems, acting
        without a user or customer credential.

        - `type: optional "system_actor"`

          default: system_actor

        - `service: optional string or null`

          Name of the automated process that performed the action, when known.

      - `AgentActor object`

        An agent acting under its own identity rather than a user's.

        - `type: optional "agent_actor"`

          default: agent_actor

        - `agent_id: string`

          The agent's ID, such as "cagt_01HX...".

      - `AdminAPIKeyActor object`

        - `type: optional "admin_api_key_actor"`

          default: admin_api_key_actor

        - `admin_api_key_id: string`

        - `ip_address: string`

        - `user_agent: string`

      - `ServiceAccountActor object`

        - `type: optional "service_account_actor"`

          default: service_account_actor

        - `ip_address: string`

        - `service_account_id: string`

        - `user_agent: string`

      - `ScimDirectorySyncActor object`

        - `type: optional "scim_directory_sync_actor"`

          default: scim_directory_sync_actor

        - `directory_id: string`

        - `workos_event_id: string`

        - `idp_connection_type: optional string or null`

      - `FederatedIdentityActor object`

        A federated external workload authenticated via a verified OIDC token.

        Carries the verified issuer, subject, and audience claims from the
        presented JWT.

        - `type: optional "federated_identity_actor"`

          default: federated_identity_actor

        - `issuer: string`

        - `subject: string`

        - `audience: optional array of string`

        - `ip_address: optional string or null`

        - `user_agent: optional string or null`

      - `FederatedActor object`

        An external identity asserted by a trusted provider — a cloud-provider
        gateway or a customer-registered federation issuer — acting without an
        Anthropic-provisioned account or service account.

        - `type: optional "federated_actor"`

          default: federated_actor

        - `provider: Aws or Azure or Gcp or Oidc`

          - `Aws object`

            Asserting party: the AWS account the organization is bound to.

            - `type: optional "aws"`

              default: aws

            - `account_id: string`

            - `signed_principal: string`

              The AWS-signed ARN of the IAM principal that requested the token.

          - `Azure object`

            Asserting party: the Azure subscription the organization is bound to.

            - `type: optional "azure"`

              default: azure

            - `subscription_id: string`

          - `Gcp object`

            Asserting party: the GCP project the organization is bound to.

            - `type: optional "gcp"`

              default: gcp

            - `project_number: string`

          - `Oidc object`

            Asserting party: a customer-registered OIDC federation issuer.

            - `type: optional "oidc"`

              default: oidc

            - `issuer: optional string or null`

              The federation issuer's URL. Null when the presented credential failed verification.

        - `ip_address: optional string or null`

        - `subject: optional string or null`

          The provider's verified identifier for the caller; its form depends on the provider.

        - `user_agent: optional string or null`

      - `AttestedDeviceActor object`

        An attested mobile device authenticated via Apple App Attest.

        - `type: optional "attested_device_actor"`

          default: attested_device_actor

        - `external_client_id: string`

        - `kid_hash: string`

        - `ip_address: optional string or null`

        - `user_agent: optional string or null`

    - `memory_id: string`

      The memory ID of the knowledge document that was created, e.g. "mem_...".

    - `scan_project_id: string`

      The scan project the document belongs to, e.g. "spj_...".

    - `workspace_id: string`

      The workspace the scan project belongs to, e.g. "wrkspc_...".

    - `id: optional string`

      Unique identifier for the activity e.g. 'activity_abcd1234'

    - `access_via: optional "member" or "organization_admin" or "organization_capability" or 3 more or null`

      How the actor was authorized to make this change: "owner" (the scan project's owner), "member" (an individually added member), "organization_share" (the project is shared with the actor's organization), "organization_admin" (an administrator of the organization's security scanning), or "organization_capability" (one of the organization's all-projects capabilities, such as "Manage all projects", which apply to every project in their workspace). Absent when no project relationship was involved; events recorded before this field was introduced omit it.

      - `"member"`

      - `"organization_admin"`

      - `"organization_capability"`

      - `"organization_share"`

      - `"owner"`

      - `"unspecified"`

    - `created_at: optional string`

      When this activity occurred.

      format: date-time

    - `memory_version_id: optional string or null`

      The version of the document this change produced, e.g. "memver_...", which links this event to the document's version history; absent in the rare case that no version identifier is available for the change.

    - `organization_id: optional string or null`

      Organization ID this activity is associated with

    - `organization_uuid: optional string or null`

      Organization UUID where the activity occurred. Null when the activity is not tied to an organization (for example, login and logout events or calls to the Compliance API).

  - `ClaudeSecurityKnowledgeDocumentDeleted object`

    A knowledge document was deleted from a Claude Security scan project.

    - `type: optional "claude_security_knowledge_document_deleted"`

      default: claude_security_knowledge_document_deleted

    - `actor: APIActor or UserActor or UnauthenticatedUserActor or 9 more`

      - `APIActor object`

        - `type: optional "api_actor"`

          default: api_actor

        - `api_key_id: string`

        - `ip_address: string`

        - `user_agent: string`

      - `UserActor object`

        - `type: optional "user_actor"`

          default: user_actor

        - `email_address: string`

          format: email

        - `ip_address: string`

        - `user_agent: string`

        - `user_id: string`

      - `UnauthenticatedUserActor object`

        - `type: optional "unauthenticated_user_actor"`

          default: unauthenticated_user_actor

        - `ip_address: string`

        - `user_agent: string`

        - `unauthenticated_email_address: optional string or null`

          format: email

      - `AnthropicActor object`

        - `type: optional "anthropic_actor"`

          default: anthropic_actor

        - `email_address: optional string or null`

          format: email

      - `SystemActor object`

        Automated background processing performed by Anthropic systems, acting
        without a user or customer credential.

        - `type: optional "system_actor"`

          default: system_actor

        - `service: optional string or null`

          Name of the automated process that performed the action, when known.

      - `AgentActor object`

        An agent acting under its own identity rather than a user's.

        - `type: optional "agent_actor"`

          default: agent_actor

        - `agent_id: string`

          The agent's ID, such as "cagt_01HX...".

      - `AdminAPIKeyActor object`

        - `type: optional "admin_api_key_actor"`

          default: admin_api_key_actor

        - `admin_api_key_id: string`

        - `ip_address: string`

        - `user_agent: string`

      - `ServiceAccountActor object`

        - `type: optional "service_account_actor"`

          default: service_account_actor

        - `ip_address: string`

        - `service_account_id: string`

        - `user_agent: string`

      - `ScimDirectorySyncActor object`

        - `type: optional "scim_directory_sync_actor"`

          default: scim_directory_sync_actor

        - `directory_id: string`

        - `workos_event_id: string`

        - `idp_connection_type: optional string or null`

      - `FederatedIdentityActor object`

        A federated external workload authenticated via a verified OIDC token.

        Carries the verified issuer, subject, and audience claims from the
        presented JWT.

        - `type: optional "federated_identity_actor"`

          default: federated_identity_actor

        - `issuer: string`

        - `subject: string`

        - `audience: optional array of string`

        - `ip_address: optional string or null`

        - `user_agent: optional string or null`

      - `FederatedActor object`

        An external identity asserted by a trusted provider — a cloud-provider
        gateway or a customer-registered federation issuer — acting without an
        Anthropic-provisioned account or service account.

        - `type: optional "federated_actor"`

          default: federated_actor

        - `provider: Aws or Azure or Gcp or Oidc`

          - `Aws object`

            Asserting party: the AWS account the organization is bound to.

            - `type: optional "aws"`

              default: aws

            - `account_id: string`

            - `signed_principal: string`

              The AWS-signed ARN of the IAM principal that requested the token.

          - `Azure object`

            Asserting party: the Azure subscription the organization is bound to.

            - `type: optional "azure"`

              default: azure

            - `subscription_id: string`

          - `Gcp object`

            Asserting party: the GCP project the organization is bound to.

            - `type: optional "gcp"`

              default: gcp

            - `project_number: string`

          - `Oidc object`

            Asserting party: a customer-registered OIDC federation issuer.

            - `type: optional "oidc"`

              default: oidc

            - `issuer: optional string or null`

              The federation issuer's URL. Null when the presented credential failed verification.

        - `ip_address: optional string or null`

        - `subject: optional string or null`

          The provider's verified identifier for the caller; its form depends on the provider.

        - `user_agent: optional string or null`

      - `AttestedDeviceActor object`

        An attested mobile device authenticated via Apple App Attest.

        - `type: optional "attested_device_actor"`

          default: attested_device_actor

        - `external_client_id: string`

        - `kid_hash: string`

        - `ip_address: optional string or null`

        - `user_agent: optional string or null`

    - `memory_id: string`

      The memory ID of the knowledge document that was deleted, e.g. "mem_..."; empty when the deletion did not return the document's ID.

    - `scan_project_id: string`

      The scan project the document belonged to, e.g. "spj_...".

    - `workspace_id: string`

      The workspace the scan project belongs to, e.g. "wrkspc_...".

    - `id: optional string`

      Unique identifier for the activity e.g. 'activity_abcd1234'

    - `access_via: optional "member" or "organization_admin" or "organization_capability" or 3 more or null`

      How the actor was authorized to make this change: "owner" (the scan project's owner), "member" (an individually added member), "organization_share" (the project is shared with the actor's organization), "organization_admin" (an administrator of the organization's security scanning), or "organization_capability" (one of the organization's all-projects capabilities, such as "Manage all projects", which apply to every project in their workspace). Absent when no project relationship was involved.

      - `"member"`

      - `"organization_admin"`

      - `"organization_capability"`

      - `"organization_share"`

      - `"owner"`

      - `"unspecified"`

    - `created_at: optional string`

      When this activity occurred.

      format: date-time

    - `organization_id: optional string or null`

      Organization ID this activity is associated with

    - `organization_uuid: optional string or null`

      Organization UUID where the activity occurred. Null when the activity is not tied to an organization (for example, login and logout events or calls to the Compliance API).

    - `previous_memory_version_id: optional string or null`

      The document's current version when it was deleted, e.g. "memver_...", which links this event to the document's version history; absent when it could not be confirmed which version was deleted.

  - `ClaudeSecurityKnowledgeDocumentUpdated object`

    A Claude Security scan project's knowledge document, such as its threat model, was changed.

    - `type: optional "claude_security_knowledge_document_updated"`

      default: claude_security_knowledge_document_updated

    - `actor: APIActor or UserActor or UnauthenticatedUserActor or 9 more`

      - `APIActor object`

        - `type: optional "api_actor"`

          default: api_actor

        - `api_key_id: string`

        - `ip_address: string`

        - `user_agent: string`

      - `UserActor object`

        - `type: optional "user_actor"`

          default: user_actor

        - `email_address: string`

          format: email

        - `ip_address: string`

        - `user_agent: string`

        - `user_id: string`

      - `UnauthenticatedUserActor object`

        - `type: optional "unauthenticated_user_actor"`

          default: unauthenticated_user_actor

        - `ip_address: string`

        - `user_agent: string`

        - `unauthenticated_email_address: optional string or null`

          format: email

      - `AnthropicActor object`

        - `type: optional "anthropic_actor"`

          default: anthropic_actor

        - `email_address: optional string or null`

          format: email

      - `SystemActor object`

        Automated background processing performed by Anthropic systems, acting
        without a user or customer credential.

        - `type: optional "system_actor"`

          default: system_actor

        - `service: optional string or null`

          Name of the automated process that performed the action, when known.

      - `AgentActor object`

        An agent acting under its own identity rather than a user's.

        - `type: optional "agent_actor"`

          default: agent_actor

        - `agent_id: string`

          The agent's ID, such as "cagt_01HX...".

      - `AdminAPIKeyActor object`

        - `type: optional "admin_api_key_actor"`

          default: admin_api_key_actor

        - `admin_api_key_id: string`

        - `ip_address: string`

        - `user_agent: string`

      - `ServiceAccountActor object`

        - `type: optional "service_account_actor"`

          default: service_account_actor

        - `ip_address: string`

        - `service_account_id: string`

        - `user_agent: string`

      - `ScimDirectorySyncActor object`

        - `type: optional "scim_directory_sync_actor"`

          default: scim_directory_sync_actor

        - `directory_id: string`

        - `workos_event_id: string`

        - `idp_connection_type: optional string or null`

      - `FederatedIdentityActor object`

        A federated external workload authenticated via a verified OIDC token.

        Carries the verified issuer, subject, and audience claims from the
        presented JWT.

        - `type: optional "federated_identity_actor"`

          default: federated_identity_actor

        - `issuer: string`

        - `subject: string`

        - `audience: optional array of string`

        - `ip_address: optional string or null`

        - `user_agent: optional string or null`

      - `FederatedActor object`

        An external identity asserted by a trusted provider — a cloud-provider
        gateway or a customer-registered federation issuer — acting without an
        Anthropic-provisioned account or service account.

        - `type: optional "federated_actor"`

          default: federated_actor

        - `provider: Aws or Azure or Gcp or Oidc`

          - `Aws object`

            Asserting party: the AWS account the organization is bound to.

            - `type: optional "aws"`

              default: aws

            - `account_id: string`

            - `signed_principal: string`

              The AWS-signed ARN of the IAM principal that requested the token.

          - `Azure object`

            Asserting party: the Azure subscription the organization is bound to.

            - `type: optional "azure"`

              default: azure

            - `subscription_id: string`

          - `Gcp object`

            Asserting party: the GCP project the organization is bound to.

            - `type: optional "gcp"`

              default: gcp

            - `project_number: string`

          - `Oidc object`

            Asserting party: a customer-registered OIDC federation issuer.

            - `type: optional "oidc"`

              default: oidc

            - `issuer: optional string or null`

              The federation issuer's URL. Null when the presented credential failed verification.

        - `ip_address: optional string or null`

        - `subject: optional string or null`

          The provider's verified identifier for the caller; its form depends on the provider.

        - `user_agent: optional string or null`

      - `AttestedDeviceActor object`

        An attested mobile device authenticated via Apple App Attest.

        - `type: optional "attested_device_actor"`

          default: attested_device_actor

        - `external_client_id: string`

        - `kid_hash: string`

        - `ip_address: optional string or null`

        - `user_agent: optional string or null`

    - `memory_id: string`

      The memory ID of the knowledge document that was changed, e.g. "mem_...".

    - `scan_project_id: string`

      The scan project the document belongs to, e.g. "spj_...".

    - `workspace_id: string`

      The workspace the scan project belongs to, e.g. "wrkspc_...".

    - `id: optional string`

      Unique identifier for the activity e.g. 'activity_abcd1234'

    - `access_via: optional "member" or "organization_admin" or "organization_capability" or 3 more or null`

      How the actor was authorized to make this change: "owner" (the scan project's owner), "member" (an individually added member), "organization_share" (the project is shared with the actor's organization), "organization_admin" (an administrator of the organization's security scanning), or "organization_capability" (one of the organization's all-projects capabilities, such as "Manage all projects", which apply to every project in their workspace). Absent when no project relationship was involved; events recorded before this field was introduced omit it.

      - `"member"`

      - `"organization_admin"`

      - `"organization_capability"`

      - `"organization_share"`

      - `"owner"`

      - `"unspecified"`

    - `created_at: optional string`

      When this activity occurred.

      format: date-time

    - `memory_version_id: optional string or null`

      The version of the document this change produced, e.g. "memver_...", which links this event to the document's version history; absent in the rare case that no version identifier is available for the change.

    - `organization_id: optional string or null`

      Organization ID this activity is associated with

    - `organization_uuid: optional string or null`

      Organization UUID where the activity occurred. Null when the activity is not tied to an organization (for example, login and logout events or calls to the Compliance API).

    - `updated_fields: optional array of string`

      The parts of the document that were changed: "content" (its text), "name". Absent or empty on events that did not record which parts were changed.

  - `ClaudeSecurityKnowledgeDocumentVersionRestored object`

    An earlier version of a Claude Security scan project's knowledge document, such as its threat model, was written back as the document's newest version.

    - `type: optional "claude_security_knowledge_document_version_restored"`

      default: claude_security_knowledge_document_version_restored

    - `actor: APIActor or UserActor or UnauthenticatedUserActor or 9 more`

      - `APIActor object`

        - `type: optional "api_actor"`

          default: api_actor

        - `api_key_id: string`

        - `ip_address: string`

        - `user_agent: string`

      - `UserActor object`

        - `type: optional "user_actor"`

          default: user_actor

        - `email_address: string`

          format: email

        - `ip_address: string`

        - `user_agent: string`

        - `user_id: string`

      - `UnauthenticatedUserActor object`

        - `type: optional "unauthenticated_user_actor"`

          default: unauthenticated_user_actor

        - `ip_address: string`

        - `user_agent: string`

        - `unauthenticated_email_address: optional string or null`

          format: email

      - `AnthropicActor object`

        - `type: optional "anthropic_actor"`

          default: anthropic_actor

        - `email_address: optional string or null`

          format: email

      - `SystemActor object`

        Automated background processing performed by Anthropic systems, acting
        without a user or customer credential.

        - `type: optional "system_actor"`

          default: system_actor

        - `service: optional string or null`

          Name of the automated process that performed the action, when known.

      - `AgentActor object`

        An agent acting under its own identity rather than a user's.

        - `type: optional "agent_actor"`

          default: agent_actor

        - `agent_id: string`

          The agent's ID, such as "cagt_01HX...".

      - `AdminAPIKeyActor object`

        - `type: optional "admin_api_key_actor"`

          default: admin_api_key_actor

        - `admin_api_key_id: string`

        - `ip_address: string`

        - `user_agent: string`

      - `ServiceAccountActor object`

        - `type: optional "service_account_actor"`

          default: service_account_actor

        - `ip_address: string`

        - `service_account_id: string`

        - `user_agent: string`

      - `ScimDirectorySyncActor object`

        - `type: optional "scim_directory_sync_actor"`

          default: scim_directory_sync_actor

        - `directory_id: string`

        - `workos_event_id: string`

        - `idp_connection_type: optional string or null`

      - `FederatedIdentityActor object`

        A federated external workload authenticated via a verified OIDC token.

        Carries the verified issuer, subject, and audience claims from the
        presented JWT.

        - `type: optional "federated_identity_actor"`

          default: federated_identity_actor

        - `issuer: string`

        - `subject: string`

        - `audience: optional array of string`

        - `ip_address: optional string or null`

        - `user_agent: optional string or null`

      - `FederatedActor object`

        An external identity asserted by a trusted provider — a cloud-provider
        gateway or a customer-registered federation issuer — acting without an
        Anthropic-provisioned account or service account.

        - `type: optional "federated_actor"`

          default: federated_actor

        - `provider: Aws or Azure or Gcp or Oidc`

          - `Aws object`

            Asserting party: the AWS account the organization is bound to.

            - `type: optional "aws"`

              default: aws

            - `account_id: string`

            - `signed_principal: string`

              The AWS-signed ARN of the IAM principal that requested the token.

          - `Azure object`

            Asserting party: the Azure subscription the organization is bound to.

            - `type: optional "azure"`

              default: azure

            - `subscription_id: string`

          - `Gcp object`

            Asserting party: the GCP project the organization is bound to.

            - `type: optional "gcp"`

              default: gcp

            - `project_number: string`

          - `Oidc object`

            Asserting party: a customer-registered OIDC federation issuer.

            - `type: optional "oidc"`

              default: oidc

            - `issuer: optional string or null`

              The federation issuer's URL. Null when the presented credential failed verification.

        - `ip_address: optional string or null`

        - `subject: optional string or null`

          The provider's verified identifier for the caller; its form depends on the provider.

        - `user_agent: optional string or null`

      - `AttestedDeviceActor object`

        An attested mobile device authenticated via Apple App Attest.

        - `type: optional "attested_device_actor"`

          default: attested_device_actor

        - `external_client_id: string`

        - `kid_hash: string`

        - `ip_address: optional string or null`

        - `user_agent: optional string or null`

    - `memory_id: string`

      The memory ID of the knowledge document that was restored, e.g. "mem_...".

    - `restored_from_memory_version_id: string`

      The earlier version whose text was written back, e.g. "memver_...".

    - `scan_project_id: string`

      The scan project the document belongs to, e.g. "spj_...".

    - `workspace_id: string`

      The workspace the scan project belongs to, e.g. "wrkspc_...".

    - `id: optional string`

      Unique identifier for the activity e.g. 'activity_abcd1234'

    - `access_via: optional "member" or "organization_admin" or "organization_capability" or 3 more or null`

      How the actor was authorized to make this change: "owner" (the scan project's owner), "member" (an individually added member), "organization_share" (the project is shared with the actor's organization), "organization_admin" (an administrator of the organization's security scanning), or "organization_capability" (one of the organization's all-projects capabilities, such as "Manage all projects", which apply to every project in their workspace). Absent when no project relationship was involved; events recorded before this field was introduced omit it.

      - `"member"`

      - `"organization_admin"`

      - `"organization_capability"`

      - `"organization_share"`

      - `"owner"`

      - `"unspecified"`

    - `created_at: optional string`

      When this activity occurred.

      format: date-time

    - `memory_version_id: optional string or null`

      The new version this restore produced, e.g. "memver_...", which links this event to the document's version history; absent in the rare case that no version identifier is available for the change.

    - `organization_id: optional string or null`

      Organization ID this activity is associated with

    - `organization_uuid: optional string or null`

      Organization UUID where the activity occurred. Null when the activity is not tied to an organization (for example, login and logout events or calls to the Compliance API).

  - `ClaudeSecurityScanProjectAssetAdded object`

    A repository was added to a Claude Security scan project.

    - `type: optional "claude_security_scan_project_asset_added"`

      default: claude_security_scan_project_asset_added

    - `actor: APIActor or UserActor or UnauthenticatedUserActor or 9 more`

      - `APIActor object`

        - `type: optional "api_actor"`

          default: api_actor

        - `api_key_id: string`

        - `ip_address: string`

        - `user_agent: string`

      - `UserActor object`

        - `type: optional "user_actor"`

          default: user_actor

        - `email_address: string`

          format: email

        - `ip_address: string`

        - `user_agent: string`

        - `user_id: string`

      - `UnauthenticatedUserActor object`

        - `type: optional "unauthenticated_user_actor"`

          default: unauthenticated_user_actor

        - `ip_address: string`

        - `user_agent: string`

        - `unauthenticated_email_address: optional string or null`

          format: email

      - `AnthropicActor object`

        - `type: optional "anthropic_actor"`

          default: anthropic_actor

        - `email_address: optional string or null`

          format: email

      - `SystemActor object`

        Automated background processing performed by Anthropic systems, acting
        without a user or customer credential.

        - `type: optional "system_actor"`

          default: system_actor

        - `service: optional string or null`

          Name of the automated process that performed the action, when known.

      - `AgentActor object`

        An agent acting under its own identity rather than a user's.

        - `type: optional "agent_actor"`

          default: agent_actor

        - `agent_id: string`

          The agent's ID, such as "cagt_01HX...".

      - `AdminAPIKeyActor object`

        - `type: optional "admin_api_key_actor"`

          default: admin_api_key_actor

        - `admin_api_key_id: string`

        - `ip_address: string`

        - `user_agent: string`

      - `ServiceAccountActor object`

        - `type: optional "service_account_actor"`

          default: service_account_actor

        - `ip_address: string`

        - `service_account_id: string`

        - `user_agent: string`

      - `ScimDirectorySyncActor object`

        - `type: optional "scim_directory_sync_actor"`

          default: scim_directory_sync_actor

        - `directory_id: string`

        - `workos_event_id: string`

        - `idp_connection_type: optional string or null`

      - `FederatedIdentityActor object`

        A federated external workload authenticated via a verified OIDC token.

        Carries the verified issuer, subject, and audience claims from the
        presented JWT.

        - `type: optional "federated_identity_actor"`

          default: federated_identity_actor

        - `issuer: string`

        - `subject: string`

        - `audience: optional array of string`

        - `ip_address: optional string or null`

        - `user_agent: optional string or null`

      - `FederatedActor object`

        An external identity asserted by a trusted provider — a cloud-provider
        gateway or a customer-registered federation issuer — acting without an
        Anthropic-provisioned account or service account.

        - `type: optional "federated_actor"`

          default: federated_actor

        - `provider: Aws or Azure or Gcp or Oidc`

          - `Aws object`

            Asserting party: the AWS account the organization is bound to.

            - `type: optional "aws"`

              default: aws

            - `account_id: string`

            - `signed_principal: string`

              The AWS-signed ARN of the IAM principal that requested the token.

          - `Azure object`

            Asserting party: the Azure subscription the organization is bound to.

            - `type: optional "azure"`

              default: azure

            - `subscription_id: string`

          - `Gcp object`

            Asserting party: the GCP project the organization is bound to.

            - `type: optional "gcp"`

              default: gcp

            - `project_number: string`

          - `Oidc object`

            Asserting party: a customer-registered OIDC federation issuer.

            - `type: optional "oidc"`

              default: oidc

            - `issuer: optional string or null`

              The federation issuer's URL. Null when the presented credential failed verification.

        - `ip_address: optional string or null`

        - `subject: optional string or null`

          The provider's verified identifier for the caller; its form depends on the provider.

        - `user_agent: optional string or null`

      - `AttestedDeviceActor object`

        An attested mobile device authenticated via Apple App Attest.

        - `type: optional "attested_device_actor"`

          default: attested_device_actor

        - `external_client_id: string`

        - `kid_hash: string`

        - `ip_address: optional string or null`

        - `user_agent: optional string or null`

    - `asset_id: string`

      The asset ID of the repository, e.g. "asst_...".

    - `scan_project_id: string`

      The scan project the repository was added to, e.g. "spj_...".

    - `workspace_id: string`

      The workspace the scan project belongs to, e.g. "wrkspc_...".

    - `id: optional string`

      Unique identifier for the activity e.g. 'activity_abcd1234'

    - `access_via: optional "member" or "organization_admin" or "organization_capability" or 3 more or null`

      How the actor was authorized to make this change: "owner" (the scan project's owner), "member" (an individually added member), "organization_share" (the project is shared with the actor's organization), "organization_admin" (an administrator of the organization's security scanning), or "organization_capability" (one of the organization's all-projects capabilities, such as "Manage all projects", which apply to every project in their workspace). Absent when no project relationship was involved.

      - `"member"`

      - `"organization_admin"`

      - `"organization_capability"`

      - `"organization_share"`

      - `"owner"`

      - `"unspecified"`

    - `created_at: optional string`

      When this activity occurred.

      format: date-time

    - `organization_id: optional string or null`

      Organization ID this activity is associated with

    - `organization_uuid: optional string or null`

      Organization UUID where the activity occurred. Null when the activity is not tied to an organization (for example, login and logout events or calls to the Compliance API).

  - `ClaudeSecurityScanProjectAssetRemoved object`

    A repository was removed from a Claude Security scan project.

    - `type: optional "claude_security_scan_project_asset_removed"`

      default: claude_security_scan_project_asset_removed

    - `actor: APIActor or UserActor or UnauthenticatedUserActor or 9 more`

      - `APIActor object`

        - `type: optional "api_actor"`

          default: api_actor

        - `api_key_id: string`

        - `ip_address: string`

        - `user_agent: string`

      - `UserActor object`

        - `type: optional "user_actor"`

          default: user_actor

        - `email_address: string`

          format: email

        - `ip_address: string`

        - `user_agent: string`

        - `user_id: string`

      - `UnauthenticatedUserActor object`

        - `type: optional "unauthenticated_user_actor"`

          default: unauthenticated_user_actor

        - `ip_address: string`

        - `user_agent: string`

        - `unauthenticated_email_address: optional string or null`

          format: email

      - `AnthropicActor object`

        - `type: optional "anthropic_actor"`

          default: anthropic_actor

        - `email_address: optional string or null`

          format: email

      - `SystemActor object`

        Automated background processing performed by Anthropic systems, acting
        without a user or customer credential.

        - `type: optional "system_actor"`

          default: system_actor

        - `service: optional string or null`

          Name of the automated process that performed the action, when known.

      - `AgentActor object`

        An agent acting under its own identity rather than a user's.

        - `type: optional "agent_actor"`

          default: agent_actor

        - `agent_id: string`

          The agent's ID, such as "cagt_01HX...".

      - `AdminAPIKeyActor object`

        - `type: optional "admin_api_key_actor"`

          default: admin_api_key_actor

        - `admin_api_key_id: string`

        - `ip_address: string`

        - `user_agent: string`

      - `ServiceAccountActor object`

        - `type: optional "service_account_actor"`

          default: service_account_actor

        - `ip_address: string`

        - `service_account_id: string`

        - `user_agent: string`

      - `ScimDirectorySyncActor object`

        - `type: optional "scim_directory_sync_actor"`

          default: scim_directory_sync_actor

        - `directory_id: string`

        - `workos_event_id: string`

        - `idp_connection_type: optional string or null`

      - `FederatedIdentityActor object`

        A federated external workload authenticated via a verified OIDC token.

        Carries the verified issuer, subject, and audience claims from the
        presented JWT.

        - `type: optional "federated_identity_actor"`

          default: federated_identity_actor

        - `issuer: string`

        - `subject: string`

        - `audience: optional array of string`

        - `ip_address: optional string or null`

        - `user_agent: optional string or null`

      - `FederatedActor object`

        An external identity asserted by a trusted provider — a cloud-provider
        gateway or a customer-registered federation issuer — acting without an
        Anthropic-provisioned account or service account.

        - `type: optional "federated_actor"`

          default: federated_actor

        - `provider: Aws or Azure or Gcp or Oidc`

          - `Aws object`

            Asserting party: the AWS account the organization is bound to.

            - `type: optional "aws"`

              default: aws

            - `account_id: string`

            - `signed_principal: string`

              The AWS-signed ARN of the IAM principal that requested the token.

          - `Azure object`

            Asserting party: the Azure subscription the organization is bound to.

            - `type: optional "azure"`

              default: azure

            - `subscription_id: string`

          - `Gcp object`

            Asserting party: the GCP project the organization is bound to.

            - `type: optional "gcp"`

              default: gcp

            - `project_number: string`

          - `Oidc object`

            Asserting party: a customer-registered OIDC federation issuer.

            - `type: optional "oidc"`

              default: oidc

            - `issuer: optional string or null`

              The federation issuer's URL. Null when the presented credential failed verification.

        - `ip_address: optional string or null`

        - `subject: optional string or null`

          The provider's verified identifier for the caller; its form depends on the provider.

        - `user_agent: optional string or null`

      - `AttestedDeviceActor object`

        An attested mobile device authenticated via Apple App Attest.

        - `type: optional "attested_device_actor"`

          default: attested_device_actor

        - `external_client_id: string`

        - `kid_hash: string`

        - `ip_address: optional string or null`

        - `user_agent: optional string or null`

    - `asset_id: string`

      The asset ID of the repository, e.g. "asst_...".

    - `scan_project_id: string`

      The scan project the repository was removed from, e.g. "spj_...".

    - `workspace_id: string`

      The workspace the scan project belongs to, e.g. "wrkspc_...".

    - `id: optional string`

      Unique identifier for the activity e.g. 'activity_abcd1234'

    - `access_via: optional "member" or "organization_admin" or "organization_capability" or 3 more or null`

      How the actor was authorized to make this change: "owner" (the scan project's owner), "member" (an individually added member), "organization_share" (the project is shared with the actor's organization), "organization_admin" (an administrator of the organization's security scanning), or "organization_capability" (one of the organization's all-projects capabilities, such as "Manage all projects", which apply to every project in their workspace). Absent when no project relationship was involved.

      - `"member"`

      - `"organization_admin"`

      - `"organization_capability"`

      - `"organization_share"`

      - `"owner"`

      - `"unspecified"`

    - `created_at: optional string`

      When this activity occurred.

      format: date-time

    - `organization_id: optional string or null`

      Organization ID this activity is associated with

    - `organization_uuid: optional string or null`

      Organization UUID where the activity occurred. Null when the activity is not tied to an organization (for example, login and logout events or calls to the Compliance API).

  - `ClaudeSecurityScanProjectAssetUpdated object`

    A repository's scan settings, such as its branch or directories, were changed in a Claude Security scan project.

    - `type: optional "claude_security_scan_project_asset_updated"`

      default: claude_security_scan_project_asset_updated

    - `actor: APIActor or UserActor or UnauthenticatedUserActor or 9 more`

      - `APIActor object`

        - `type: optional "api_actor"`

          default: api_actor

        - `api_key_id: string`

        - `ip_address: string`

        - `user_agent: string`

      - `UserActor object`

        - `type: optional "user_actor"`

          default: user_actor

        - `email_address: string`

          format: email

        - `ip_address: string`

        - `user_agent: string`

        - `user_id: string`

      - `UnauthenticatedUserActor object`

        - `type: optional "unauthenticated_user_actor"`

          default: unauthenticated_user_actor

        - `ip_address: string`

        - `user_agent: string`

        - `unauthenticated_email_address: optional string or null`

          format: email

      - `AnthropicActor object`

        - `type: optional "anthropic_actor"`

          default: anthropic_actor

        - `email_address: optional string or null`

          format: email

      - `SystemActor object`

        Automated background processing performed by Anthropic systems, acting
        without a user or customer credential.

        - `type: optional "system_actor"`

          default: system_actor

        - `service: optional string or null`

          Name of the automated process that performed the action, when known.

      - `AgentActor object`

        An agent acting under its own identity rather than a user's.

        - `type: optional "agent_actor"`

          default: agent_actor

        - `agent_id: string`

          The agent's ID, such as "cagt_01HX...".

      - `AdminAPIKeyActor object`

        - `type: optional "admin_api_key_actor"`

          default: admin_api_key_actor

        - `admin_api_key_id: string`

        - `ip_address: string`

        - `user_agent: string`

      - `ServiceAccountActor object`

        - `type: optional "service_account_actor"`

          default: service_account_actor

        - `ip_address: string`

        - `service_account_id: string`

        - `user_agent: string`

      - `ScimDirectorySyncActor object`

        - `type: optional "scim_directory_sync_actor"`

          default: scim_directory_sync_actor

        - `directory_id: string`

        - `workos_event_id: string`

        - `idp_connection_type: optional string or null`

      - `FederatedIdentityActor object`

        A federated external workload authenticated via a verified OIDC token.

        Carries the verified issuer, subject, and audience claims from the
        presented JWT.

        - `type: optional "federated_identity_actor"`

          default: federated_identity_actor

        - `issuer: string`

        - `subject: string`

        - `audience: optional array of string`

        - `ip_address: optional string or null`

        - `user_agent: optional string or null`

      - `FederatedActor object`

        An external identity asserted by a trusted provider — a cloud-provider
        gateway or a customer-registered federation issuer — acting without an
        Anthropic-provisioned account or service account.

        - `type: optional "federated_actor"`

          default: federated_actor

        - `provider: Aws or Azure or Gcp or Oidc`

          - `Aws object`

            Asserting party: the AWS account the organization is bound to.

            - `type: optional "aws"`

              default: aws

            - `account_id: string`

            - `signed_principal: string`

              The AWS-signed ARN of the IAM principal that requested the token.

          - `Azure object`

            Asserting party: the Azure subscription the organization is bound to.

            - `type: optional "azure"`

              default: azure

            - `subscription_id: string`

          - `Gcp object`

            Asserting party: the GCP project the organization is bound to.

            - `type: optional "gcp"`

              default: gcp

            - `project_number: string`

          - `Oidc object`

            Asserting party: a customer-registered OIDC federation issuer.

            - `type: optional "oidc"`

              default: oidc

            - `issuer: optional string or null`

              The federation issuer's URL. Null when the presented credential failed verification.

        - `ip_address: optional string or null`

        - `subject: optional string or null`

          The provider's verified identifier for the caller; its form depends on the provider.

        - `user_agent: optional string or null`

      - `AttestedDeviceActor object`

        An attested mobile device authenticated via Apple App Attest.

        - `type: optional "attested_device_actor"`

          default: attested_device_actor

        - `external_client_id: string`

        - `kid_hash: string`

        - `ip_address: optional string or null`

        - `user_agent: optional string or null`

    - `asset_id: string`

      The asset ID of the repository, e.g. "asst_...".

    - `scan_project_id: string`

      The scan project the repository belongs to, e.g. "spj_...".

    - `workspace_id: string`

      The workspace the scan project belongs to, e.g. "wrkspc_...".

    - `id: optional string`

      Unique identifier for the activity e.g. 'activity_abcd1234'

    - `access_via: optional "member" or "organization_admin" or "organization_capability" or 3 more or null`

      How the actor was authorized to make this change: "owner" (the scan project's owner), "member" (an individually added member), "organization_share" (the project is shared with the actor's organization), "organization_admin" (an administrator of the organization's security scanning), or "organization_capability" (one of the organization's all-projects capabilities, such as "Manage all projects", which apply to every project in their workspace). Absent when no project relationship was involved.

      - `"member"`

      - `"organization_admin"`

      - `"organization_capability"`

      - `"organization_share"`

      - `"owner"`

      - `"unspecified"`

    - `created_at: optional string`

      When this activity occurred.

      format: date-time

    - `organization_id: optional string or null`

      Organization ID this activity is associated with

    - `organization_uuid: optional string or null`

      Organization UUID where the activity occurred. Null when the activity is not tied to an organization (for example, login and logout events or calls to the Compliance API).

    - `updated_fields: optional array of string`

      The settings whose value changed, e.g. "branch", "base_paths" (directories that are scanned) or "exclude_paths" (directories left out). The list can be empty.

  - `ClaudeSecurityScanProjectOwnershipTransferred object`

    Ownership of a Claude Security scan project was transferred to a member of the organization.

    - `type: optional "claude_security_scan_project_ownership_transferred"`

      default: claude_security_scan_project_ownership_transferred

    - `actor: APIActor or UserActor or UnauthenticatedUserActor or 9 more`

      - `APIActor object`

        - `type: optional "api_actor"`

          default: api_actor

        - `api_key_id: string`

        - `ip_address: string`

        - `user_agent: string`

      - `UserActor object`

        - `type: optional "user_actor"`

          default: user_actor

        - `email_address: string`

          format: email

        - `ip_address: string`

        - `user_agent: string`

        - `user_id: string`

      - `UnauthenticatedUserActor object`

        - `type: optional "unauthenticated_user_actor"`

          default: unauthenticated_user_actor

        - `ip_address: string`

        - `user_agent: string`

        - `unauthenticated_email_address: optional string or null`

          format: email

      - `AnthropicActor object`

        - `type: optional "anthropic_actor"`

          default: anthropic_actor

        - `email_address: optional string or null`

          format: email

      - `SystemActor object`

        Automated background processing performed by Anthropic systems, acting
        without a user or customer credential.

        - `type: optional "system_actor"`

          default: system_actor

        - `service: optional string or null`

          Name of the automated process that performed the action, when known.

      - `AgentActor object`

        An agent acting under its own identity rather than a user's.

        - `type: optional "agent_actor"`

          default: agent_actor

        - `agent_id: string`

          The agent's ID, such as "cagt_01HX...".

      - `AdminAPIKeyActor object`

        - `type: optional "admin_api_key_actor"`

          default: admin_api_key_actor

        - `admin_api_key_id: string`

        - `ip_address: string`

        - `user_agent: string`

      - `ServiceAccountActor object`

        - `type: optional "service_account_actor"`

          default: service_account_actor

        - `ip_address: string`

        - `service_account_id: string`

        - `user_agent: string`

      - `ScimDirectorySyncActor object`

        - `type: optional "scim_directory_sync_actor"`

          default: scim_directory_sync_actor

        - `directory_id: string`

        - `workos_event_id: string`

        - `idp_connection_type: optional string or null`

      - `FederatedIdentityActor object`

        A federated external workload authenticated via a verified OIDC token.

        Carries the verified issuer, subject, and audience claims from the
        presented JWT.

        - `type: optional "federated_identity_actor"`

          default: federated_identity_actor

        - `issuer: string`

        - `subject: string`

        - `audience: optional array of string`

        - `ip_address: optional string or null`

        - `user_agent: optional string or null`

      - `FederatedActor object`

        An external identity asserted by a trusted provider — a cloud-provider
        gateway or a customer-registered federation issuer — acting without an
        Anthropic-provisioned account or service account.

        - `type: optional "federated_actor"`

          default: federated_actor

        - `provider: Aws or Azure or Gcp or Oidc`

          - `Aws object`

            Asserting party: the AWS account the organization is bound to.

            - `type: optional "aws"`

              default: aws

            - `account_id: string`

            - `signed_principal: string`

              The AWS-signed ARN of the IAM principal that requested the token.

          - `Azure object`

            Asserting party: the Azure subscription the organization is bound to.

            - `type: optional "azure"`

              default: azure

            - `subscription_id: string`

          - `Gcp object`

            Asserting party: the GCP project the organization is bound to.

            - `type: optional "gcp"`

              default: gcp

            - `project_number: string`

          - `Oidc object`

            Asserting party: a customer-registered OIDC federation issuer.

            - `type: optional "oidc"`

              default: oidc

            - `issuer: optional string or null`

              The federation issuer's URL. Null when the presented credential failed verification.

        - `ip_address: optional string or null`

        - `subject: optional string or null`

          The provider's verified identifier for the caller; its form depends on the provider.

        - `user_agent: optional string or null`

      - `AttestedDeviceActor object`

        An attested mobile device authenticated via Apple App Attest.

        - `type: optional "attested_device_actor"`

          default: attested_device_actor

        - `external_client_id: string`

        - `kid_hash: string`

        - `ip_address: optional string or null`

        - `user_agent: optional string or null`

    - `new_owner_id: string`

      The person who became the scan project's owner, e.g. "user_...".

    - `scan_project_id: string`

      The scan project whose ownership was transferred, e.g. "spj_...".

    - `workspace_id: string`

      The workspace the scan project belongs to, e.g. "wrkspc_...".

    - `id: optional string`

      Unique identifier for the activity e.g. 'activity_abcd1234'

    - `access_via: optional "organization_admin" or "organization_capability" or "owner" or "unspecified" or null`

      How the actor was authorized to make this change: "owner" (the scan project's owner before the transfer), "organization_admin" (an administrator of the organization's security scanning), or "organization_capability" (one of the organization's all-projects capabilities, such as "Manage all projects", which apply to every project in their workspace); absent when no project relationship was involved.

      - `"organization_admin"`

      - `"organization_capability"`

      - `"owner"`

      - `"unspecified"`

    - `created_at: optional string`

      When this activity occurred.

      format: date-time

    - `organization_id: optional string or null`

      Organization ID this activity is associated with

    - `organization_uuid: optional string or null`

      Organization UUID where the activity occurred. Null when the activity is not tied to an organization (for example, login and logout events or calls to the Compliance API).

    - `previous_owner_id: optional string or null`

      The person who owned the scan project before the transfer, e.g. "user_..."; absent when the scan project had no owner before the transfer.

  - `ClaudeSkillAutoDisabled object`

    A skill that had been turned on for a member automatically was turned off for them automatically, not by the member; reason says why.

    - `type: optional "claude_skill_auto_disabled"`

      default: claude_skill_auto_disabled

    - `actor: APIActor or UserActor or UnauthenticatedUserActor or 9 more`

      - `APIActor object`

        - `type: optional "api_actor"`

          default: api_actor

        - `api_key_id: string`

        - `ip_address: string`

        - `user_agent: string`

      - `UserActor object`

        - `type: optional "user_actor"`

          default: user_actor

        - `email_address: string`

          format: email

        - `ip_address: string`

        - `user_agent: string`

        - `user_id: string`

      - `UnauthenticatedUserActor object`

        - `type: optional "unauthenticated_user_actor"`

          default: unauthenticated_user_actor

        - `ip_address: string`

        - `user_agent: string`

        - `unauthenticated_email_address: optional string or null`

          format: email

      - `AnthropicActor object`

        - `type: optional "anthropic_actor"`

          default: anthropic_actor

        - `email_address: optional string or null`

          format: email

      - `SystemActor object`

        Automated background processing performed by Anthropic systems, acting
        without a user or customer credential.

        - `type: optional "system_actor"`

          default: system_actor

        - `service: optional string or null`

          Name of the automated process that performed the action, when known.

      - `AgentActor object`

        An agent acting under its own identity rather than a user's.

        - `type: optional "agent_actor"`

          default: agent_actor

        - `agent_id: string`

          The agent's ID, such as "cagt_01HX...".

      - `AdminAPIKeyActor object`

        - `type: optional "admin_api_key_actor"`

          default: admin_api_key_actor

        - `admin_api_key_id: string`

        - `ip_address: string`

        - `user_agent: string`

      - `ServiceAccountActor object`

        - `type: optional "service_account_actor"`

          default: service_account_actor

        - `ip_address: string`

        - `service_account_id: string`

        - `user_agent: string`

      - `ScimDirectorySyncActor object`

        - `type: optional "scim_directory_sync_actor"`

          default: scim_directory_sync_actor

        - `directory_id: string`

        - `workos_event_id: string`

        - `idp_connection_type: optional string or null`

      - `FederatedIdentityActor object`

        A federated external workload authenticated via a verified OIDC token.

        Carries the verified issuer, subject, and audience claims from the
        presented JWT.

        - `type: optional "federated_identity_actor"`

          default: federated_identity_actor

        - `issuer: string`

        - `subject: string`

        - `audience: optional array of string`

        - `ip_address: optional string or null`

        - `user_agent: optional string or null`

      - `FederatedActor object`

        An external identity asserted by a trusted provider — a cloud-provider
        gateway or a customer-registered federation issuer — acting without an
        Anthropic-provisioned account or service account.

        - `type: optional "federated_actor"`

          default: federated_actor

        - `provider: Aws or Azure or Gcp or Oidc`

          - `Aws object`

            Asserting party: the AWS account the organization is bound to.

            - `type: optional "aws"`

              default: aws

            - `account_id: string`

            - `signed_principal: string`

              The AWS-signed ARN of the IAM principal that requested the token.

          - `Azure object`

            Asserting party: the Azure subscription the organization is bound to.

            - `type: optional "azure"`

              default: azure

            - `subscription_id: string`

          - `Gcp object`

            Asserting party: the GCP project the organization is bound to.

            - `type: optional "gcp"`

              default: gcp

            - `project_number: string`

          - `Oidc object`

            Asserting party: a customer-registered OIDC federation issuer.

            - `type: optional "oidc"`

              default: oidc

            - `issuer: optional string or null`

              The federation issuer's URL. Null when the presented credential failed verification.

        - `ip_address: optional string or null`

        - `subject: optional string or null`

          The provider's verified identifier for the caller; its form depends on the provider.

        - `user_agent: optional string or null`

      - `AttestedDeviceActor object`

        An attested mobile device authenticated via Apple App Attest.

        - `type: optional "attested_device_actor"`

          default: attested_device_actor

        - `external_client_id: string`

        - `kid_hash: string`

        - `ip_address: optional string or null`

        - `user_agent: optional string or null`

    - `reason: "auto_enable_reverted" or "content_changed" or "unspecified"`

      Why the skill was turned off automatically: "content_changed" (a change to the skill was saved or attempted, or the skill was scanned again, and it could not be confirmed as still eligible to be on automatically) or "auto_enable_reverted" (Anthropic turned off skills that had been turned on automatically; not in response to a change to this skill).

      - `"auto_enable_reverted"`

      - `"content_changed"`

      - `"unspecified"`

    - `user_id: string`

      The member the skill was turned off for.

    - `id: optional string`

      Unique identifier for the activity e.g. 'activity_abcd1234'

    - `created_at: optional string`

      When this activity occurred.

      format: date-time

    - `organization_id: optional string or null`

      Organization ID this activity is associated with

    - `organization_uuid: optional string or null`

      Organization UUID where the activity occurred. Null when the activity is not tied to an organization (for example, login and logout events or calls to the Compliance API).

    - `shared_by_user_id: optional string or null`

      For a skill that had been turned on because it was shared: the member who shared it.

    - `skill_id: optional string or null`

      The skill that was turned off.

    - `skill_name: optional string or null`

      The name of the skill that was turned off.

    - `skill_version: optional string or null`

      The version of the skill the member had just before it was turned off. Absent when not known.

  - `ClaudeSkillAutoEnabled object`

    A skill was turned on for a member automatically, not by the member; trigger gives the cause, such as another member sharing an eligible skill with them.

    - `type: optional "claude_skill_auto_enabled"`

      default: claude_skill_auto_enabled

    - `actor: APIActor or UserActor or UnauthenticatedUserActor or 9 more`

      - `APIActor object`

        - `type: optional "api_actor"`

          default: api_actor

        - `api_key_id: string`

        - `ip_address: string`

        - `user_agent: string`

      - `UserActor object`

        - `type: optional "user_actor"`

          default: user_actor

        - `email_address: string`

          format: email

        - `ip_address: string`

        - `user_agent: string`

        - `user_id: string`

      - `UnauthenticatedUserActor object`

        - `type: optional "unauthenticated_user_actor"`

          default: unauthenticated_user_actor

        - `ip_address: string`

        - `user_agent: string`

        - `unauthenticated_email_address: optional string or null`

          format: email

      - `AnthropicActor object`

        - `type: optional "anthropic_actor"`

          default: anthropic_actor

        - `email_address: optional string or null`

          format: email

      - `SystemActor object`

        Automated background processing performed by Anthropic systems, acting
        without a user or customer credential.

        - `type: optional "system_actor"`

          default: system_actor

        - `service: optional string or null`

          Name of the automated process that performed the action, when known.

      - `AgentActor object`

        An agent acting under its own identity rather than a user's.

        - `type: optional "agent_actor"`

          default: agent_actor

        - `agent_id: string`

          The agent's ID, such as "cagt_01HX...".

      - `AdminAPIKeyActor object`

        - `type: optional "admin_api_key_actor"`

          default: admin_api_key_actor

        - `admin_api_key_id: string`

        - `ip_address: string`

        - `user_agent: string`

      - `ServiceAccountActor object`

        - `type: optional "service_account_actor"`

          default: service_account_actor

        - `ip_address: string`

        - `service_account_id: string`

        - `user_agent: string`

      - `ScimDirectorySyncActor object`

        - `type: optional "scim_directory_sync_actor"`

          default: scim_directory_sync_actor

        - `directory_id: string`

        - `workos_event_id: string`

        - `idp_connection_type: optional string or null`

      - `FederatedIdentityActor object`

        A federated external workload authenticated via a verified OIDC token.

        Carries the verified issuer, subject, and audience claims from the
        presented JWT.

        - `type: optional "federated_identity_actor"`

          default: federated_identity_actor

        - `issuer: string`

        - `subject: string`

        - `audience: optional array of string`

        - `ip_address: optional string or null`

        - `user_agent: optional string or null`

      - `FederatedActor object`

        An external identity asserted by a trusted provider — a cloud-provider
        gateway or a customer-registered federation issuer — acting without an
        Anthropic-provisioned account or service account.

        - `type: optional "federated_actor"`

          default: federated_actor

        - `provider: Aws or Azure or Gcp or Oidc`

          - `Aws object`

            Asserting party: the AWS account the organization is bound to.

            - `type: optional "aws"`

              default: aws

            - `account_id: string`

            - `signed_principal: string`

              The AWS-signed ARN of the IAM principal that requested the token.

          - `Azure object`

            Asserting party: the Azure subscription the organization is bound to.

            - `type: optional "azure"`

              default: azure

            - `subscription_id: string`

          - `Gcp object`

            Asserting party: the GCP project the organization is bound to.

            - `type: optional "gcp"`

              default: gcp

            - `project_number: string`

          - `Oidc object`

            Asserting party: a customer-registered OIDC federation issuer.

            - `type: optional "oidc"`

              default: oidc

            - `issuer: optional string or null`

              The federation issuer's URL. Null when the presented credential failed verification.

        - `ip_address: optional string or null`

        - `subject: optional string or null`

          The provider's verified identifier for the caller; its form depends on the provider.

        - `user_agent: optional string or null`

      - `AttestedDeviceActor object`

        An attested mobile device authenticated via Apple App Attest.

        - `type: optional "attested_device_actor"`

          default: attested_device_actor

        - `external_client_id: string`

        - `kid_hash: string`

        - `ip_address: optional string or null`

        - `user_agent: optional string or null`

    - `trigger: "share" or "unspecified"`

      What caused the skill to be turned on automatically: "share" (another member shared it with the member, directly or through a group).

      - `"share"`

      - `"unspecified"`

    - `user_id: string`

      The member the skill was turned on for.

    - `id: optional string`

      Unique identifier for the activity e.g. 'activity_abcd1234'

    - `created_at: optional string`

      When this activity occurred.

      format: date-time

    - `organization_id: optional string or null`

      Organization ID this activity is associated with

    - `organization_uuid: optional string or null`

      Organization UUID where the activity occurred. Null when the activity is not tied to an organization (for example, login and logout events or calls to the Compliance API).

    - `shared_at: optional string or null`

      For a skill turned on because it was shared: when it was shared with the member or with their group.

      format: date-time

    - `shared_by_user_id: optional string or null`

      For a skill turned on because it was shared: the member who shared it.

    - `shared_via: optional "direct" or "group" or "unspecified" or null`

      For a skill turned on because it was shared: "direct" if shared with the member themselves, "group" if shared with a group they belong to.

      - `"direct"`

      - `"group"`

      - `"unspecified"`

    - `skill_id: optional string or null`

      The skill that was turned on.

    - `skill_name: optional string or null`

      The name of the skill that was turned on.

    - `skill_version: optional string or null`

      The version of the skill that was turned on.

  - `ClaudeSkillDownloaded object`

    A member explicitly downloaded a skill's files to their device: the Download action in Claude, a single file saved from the skill viewer, or an install they asked one of their Claude apps for. Background syncs to the Claude apps, viewing a skill in the app and services reading a skill on the member's behalf are not recorded.

    - `type: optional "claude_skill_downloaded"`

      default: claude_skill_downloaded

    - `actor: APIActor or UserActor or UnauthenticatedUserActor or 9 more`

      - `APIActor object`

        - `type: optional "api_actor"`

          default: api_actor

        - `api_key_id: string`

        - `ip_address: string`

        - `user_agent: string`

      - `UserActor object`

        - `type: optional "user_actor"`

          default: user_actor

        - `email_address: string`

          format: email

        - `ip_address: string`

        - `user_agent: string`

        - `user_id: string`

      - `UnauthenticatedUserActor object`

        - `type: optional "unauthenticated_user_actor"`

          default: unauthenticated_user_actor

        - `ip_address: string`

        - `user_agent: string`

        - `unauthenticated_email_address: optional string or null`

          format: email

      - `AnthropicActor object`

        - `type: optional "anthropic_actor"`

          default: anthropic_actor

        - `email_address: optional string or null`

          format: email

      - `SystemActor object`

        Automated background processing performed by Anthropic systems, acting
        without a user or customer credential.

        - `type: optional "system_actor"`

          default: system_actor

        - `service: optional string or null`

          Name of the automated process that performed the action, when known.

      - `AgentActor object`

        An agent acting under its own identity rather than a user's.

        - `type: optional "agent_actor"`

          default: agent_actor

        - `agent_id: string`

          The agent's ID, such as "cagt_01HX...".

      - `AdminAPIKeyActor object`

        - `type: optional "admin_api_key_actor"`

          default: admin_api_key_actor

        - `admin_api_key_id: string`

        - `ip_address: string`

        - `user_agent: string`

      - `ServiceAccountActor object`

        - `type: optional "service_account_actor"`

          default: service_account_actor

        - `ip_address: string`

        - `service_account_id: string`

        - `user_agent: string`

      - `ScimDirectorySyncActor object`

        - `type: optional "scim_directory_sync_actor"`

          default: scim_directory_sync_actor

        - `directory_id: string`

        - `workos_event_id: string`

        - `idp_connection_type: optional string or null`

      - `FederatedIdentityActor object`

        A federated external workload authenticated via a verified OIDC token.

        Carries the verified issuer, subject, and audience claims from the
        presented JWT.

        - `type: optional "federated_identity_actor"`

          default: federated_identity_actor

        - `issuer: string`

        - `subject: string`

        - `audience: optional array of string`

        - `ip_address: optional string or null`

        - `user_agent: optional string or null`

      - `FederatedActor object`

        An external identity asserted by a trusted provider — a cloud-provider
        gateway or a customer-registered federation issuer — acting without an
        Anthropic-provisioned account or service account.

        - `type: optional "federated_actor"`

          default: federated_actor

        - `provider: Aws or Azure or Gcp or Oidc`

          - `Aws object`

            Asserting party: the AWS account the organization is bound to.

            - `type: optional "aws"`

              default: aws

            - `account_id: string`

            - `signed_principal: string`

              The AWS-signed ARN of the IAM principal that requested the token.

          - `Azure object`

            Asserting party: the Azure subscription the organization is bound to.

            - `type: optional "azure"`

              default: azure

            - `subscription_id: string`

          - `Gcp object`

            Asserting party: the GCP project the organization is bound to.

            - `type: optional "gcp"`

              default: gcp

            - `project_number: string`

          - `Oidc object`

            Asserting party: a customer-registered OIDC federation issuer.

            - `type: optional "oidc"`

              default: oidc

            - `issuer: optional string or null`

              The federation issuer's URL. Null when the presented credential failed verification.

        - `ip_address: optional string or null`

        - `subject: optional string or null`

          The provider's verified identifier for the caller; its form depends on the provider.

        - `user_agent: optional string or null`

      - `AttestedDeviceActor object`

        An attested mobile device authenticated via Apple App Attest.

        - `type: optional "attested_device_actor"`

          default: attested_device_actor

        - `external_client_id: string`

        - `kid_hash: string`

        - `ip_address: optional string or null`

        - `user_agent: optional string or null`

    - `download_kind: "bundle" or "file" or "instructions" or "unspecified"`

      Whether the whole bundle, one file, or only the instructions were downloaded.

      - `"bundle"`

      - `"file"`

      - `"instructions"`

      - `"unspecified"`

    - `skill_id: string`

      The skill that was downloaded.

    - `id: optional string`

      Unique identifier for the activity e.g. 'activity_abcd1234'

    - `created_at: optional string`

      When this activity occurred.

      format: date-time

    - `marketplace_id: optional string or null`

      The marketplace of the plugin that carries the skill, if any.

    - `organization_id: optional string or null`

      Organization ID this activity is associated with

    - `organization_uuid: optional string or null`

      Organization UUID where the activity occurred. Null when the activity is not tied to an organization (for example, login and logout events or calls to the Compliance API).

    - `owner_user_id: optional string or null`

      The member who owns the skill; unset for an organization-owned skill.

    - `plugin_id: optional string or null`

      The plugin that carries the skill, if any.

    - `scope: optional "organization" or "personal" or "unspecified" or null`

      Whether the skill is a member's own or the organization's.

      - `"organization"`

      - `"personal"`

      - `"unspecified"`

    - `skill_name: optional string or null`

      The name of the skill that was downloaded.

    - `skill_version: optional string or null`

      The version that was downloaded; unset for an unversioned skill.

  - `ClaudeSkillSecurityScanOverrideUpdated object`

    An administrator allowed a skill version despite its security scan's verdict, or that allowance was revoked.

    For a skill that works as a plugin,
    claude_plugin_security_scan_override_updated is recorded instead.

    - `type: optional "claude_skill_security_scan_override_updated"`

      default: claude_skill_security_scan_override_updated

    - `action: "allowed" or "revoked" or "unspecified"`

      Whether the allowance was recorded or revoked.

      - `"allowed"`

      - `"revoked"`

      - `"unspecified"`

    - `actor: APIActor or UserActor or UnauthenticatedUserActor or 9 more`

      - `APIActor object`

        - `type: optional "api_actor"`

          default: api_actor

        - `api_key_id: string`

        - `ip_address: string`

        - `user_agent: string`

      - `UserActor object`

        - `type: optional "user_actor"`

          default: user_actor

        - `email_address: string`

          format: email

        - `ip_address: string`

        - `user_agent: string`

        - `user_id: string`

      - `UnauthenticatedUserActor object`

        - `type: optional "unauthenticated_user_actor"`

          default: unauthenticated_user_actor

        - `ip_address: string`

        - `user_agent: string`

        - `unauthenticated_email_address: optional string or null`

          format: email

      - `AnthropicActor object`

        - `type: optional "anthropic_actor"`

          default: anthropic_actor

        - `email_address: optional string or null`

          format: email

      - `SystemActor object`

        Automated background processing performed by Anthropic systems, acting
        without a user or customer credential.

        - `type: optional "system_actor"`

          default: system_actor

        - `service: optional string or null`

          Name of the automated process that performed the action, when known.

      - `AgentActor object`

        An agent acting under its own identity rather than a user's.

        - `type: optional "agent_actor"`

          default: agent_actor

        - `agent_id: string`

          The agent's ID, such as "cagt_01HX...".

      - `AdminAPIKeyActor object`

        - `type: optional "admin_api_key_actor"`

          default: admin_api_key_actor

        - `admin_api_key_id: string`

        - `ip_address: string`

        - `user_agent: string`

      - `ServiceAccountActor object`

        - `type: optional "service_account_actor"`

          default: service_account_actor

        - `ip_address: string`

        - `service_account_id: string`

        - `user_agent: string`

      - `ScimDirectorySyncActor object`

        - `type: optional "scim_directory_sync_actor"`

          default: scim_directory_sync_actor

        - `directory_id: string`

        - `workos_event_id: string`

        - `idp_connection_type: optional string or null`

      - `FederatedIdentityActor object`

        A federated external workload authenticated via a verified OIDC token.

        Carries the verified issuer, subject, and audience claims from the
        presented JWT.

        - `type: optional "federated_identity_actor"`

          default: federated_identity_actor

        - `issuer: string`

        - `subject: string`

        - `audience: optional array of string`

        - `ip_address: optional string or null`

        - `user_agent: optional string or null`

      - `FederatedActor object`

        An external identity asserted by a trusted provider — a cloud-provider
        gateway or a customer-registered federation issuer — acting without an
        Anthropic-provisioned account or service account.

        - `type: optional "federated_actor"`

          default: federated_actor

        - `provider: Aws or Azure or Gcp or Oidc`

          - `Aws object`

            Asserting party: the AWS account the organization is bound to.

            - `type: optional "aws"`

              default: aws

            - `account_id: string`

            - `signed_principal: string`

              The AWS-signed ARN of the IAM principal that requested the token.

          - `Azure object`

            Asserting party: the Azure subscription the organization is bound to.

            - `type: optional "azure"`

              default: azure

            - `subscription_id: string`

          - `Gcp object`

            Asserting party: the GCP project the organization is bound to.

            - `type: optional "gcp"`

              default: gcp

            - `project_number: string`

          - `Oidc object`

            Asserting party: a customer-registered OIDC federation issuer.

            - `type: optional "oidc"`

              default: oidc

            - `issuer: optional string or null`

              The federation issuer's URL. Null when the presented credential failed verification.

        - `ip_address: optional string or null`

        - `subject: optional string or null`

          The provider's verified identifier for the caller; its form depends on the provider.

        - `user_agent: optional string or null`

      - `AttestedDeviceActor object`

        An attested mobile device authenticated via Apple App Attest.

        - `type: optional "attested_device_actor"`

          default: attested_device_actor

        - `external_client_id: string`

        - `kid_hash: string`

        - `ip_address: optional string or null`

        - `user_agent: optional string or null`

    - `revocation_reason: "admin" or "superseded" or "unspecified"`

      Why the allowance was revoked: admin when an administrator revoked it; superseded when the system revoked it because a newer completed scan replaced the allowed one or the allowed scan was no longer on record; unspecified when the allowance was recorded. The system records a superseded revocation only when an administrator next allows or revokes on the version, so the event can come long after the allowance stopped applying, or not at all.

      - `"admin"`

      - `"superseded"`

      - `"unspecified"`

    - `scan_id: string`

      Identifier of the security scan whose verdict the decision applies to.

    - `skill_version: string`

      Version of the skill the decision applies to, as the security scan reported it.

    - `id: optional string`

      Unique identifier for the activity e.g. 'activity_abcd1234'

    - `allowed_at: optional string or null`

      When the allowance was recorded (on a revocation, when the revoked allowance had been recorded).

      format: date-time

    - `allowed_by_user_id: optional string or null`

      On a revocation, the administrator who had recorded the allowance; null on an allow, where the event's actor is the administrator who allowed it.

    - `created_at: optional string`

      When this activity occurred.

      format: date-time

    - `organization_id: optional string or null`

      Organization ID this activity is associated with

    - `organization_uuid: optional string or null`

      Organization UUID where the activity occurred. Null when the activity is not tied to an organization (for example, login and logout events or calls to the Compliance API).

    - `scan: optional object or null`

      A snapshot of the security scan in effect for the version at that moment; null when the version had no scan or the scan's result could not be read.

      - `assessment: "fail" or "pass" or "unknown" or 2 more`

        The Anthropic security scan's own verdict.

        - `"fail"`

        - `"pass"`

        - `"unknown"`

        - `"unspecified"`

        - `"warn"`

      - `combined_assessment: "fail" or "pass" or "unknown" or 2 more`

        The scan's overall verdict; never less strict than assessment. From least to most strict: pass, warn, unknown, fail.

        - `"fail"`

        - `"pass"`

        - `"unknown"`

        - `"unspecified"`

        - `"warn"`

      - `scan_id: string`

        Identifier of the scan described here. It differs from the event's scan_id when a newer completed scan had replaced the allowed one, or the allowed scan was no longer on record.

      - `content_hash: optional string or null`

        A fingerprint of the scanned files: scans with the same value scanned the same content. Null when the scan had not completed, or was recorded before fingerprints were kept.

      - `reason: optional string or null`

        The main reason code behind the scan's own warn or fail verdict, for example "covert-record-tampering".

      - `secondary_reasons: optional array of string`

        Further reason codes the scan reported.

    - `skill_id: optional string or null`

      Identifier of the skill; null when it could not be looked up.

    - `skill_name: optional string or null`

      Name of the skill (its SKILL.md name, as on the other skill activities).

  - `ClaudeSkillServedVersionUpdated object`

    A skill's served version, the version that members get, was updated: an administrator or the owner chose a version, a saved version became the served version, or an accepted library submission was published into the skill. A new version that is served as soon as it is saved may appear only as claude_skill_version_created.

    For a skill that works as a plugin, claude_plugin_served_version_updated is
    recorded instead.

    - `type: optional "claude_skill_served_version_updated"`

      default: claude_skill_served_version_updated

    - `actor: APIActor or UserActor or UnauthenticatedUserActor or 9 more`

      - `APIActor object`

        - `type: optional "api_actor"`

          default: api_actor

        - `api_key_id: string`

        - `ip_address: string`

        - `user_agent: string`

      - `UserActor object`

        - `type: optional "user_actor"`

          default: user_actor

        - `email_address: string`

          format: email

        - `ip_address: string`

        - `user_agent: string`

        - `user_id: string`

      - `UnauthenticatedUserActor object`

        - `type: optional "unauthenticated_user_actor"`

          default: unauthenticated_user_actor

        - `ip_address: string`

        - `user_agent: string`

        - `unauthenticated_email_address: optional string or null`

          format: email

      - `AnthropicActor object`

        - `type: optional "anthropic_actor"`

          default: anthropic_actor

        - `email_address: optional string or null`

          format: email

      - `SystemActor object`

        Automated background processing performed by Anthropic systems, acting
        without a user or customer credential.

        - `type: optional "system_actor"`

          default: system_actor

        - `service: optional string or null`

          Name of the automated process that performed the action, when known.

      - `AgentActor object`

        An agent acting under its own identity rather than a user's.

        - `type: optional "agent_actor"`

          default: agent_actor

        - `agent_id: string`

          The agent's ID, such as "cagt_01HX...".

      - `AdminAPIKeyActor object`

        - `type: optional "admin_api_key_actor"`

          default: admin_api_key_actor

        - `admin_api_key_id: string`

        - `ip_address: string`

        - `user_agent: string`

      - `ServiceAccountActor object`

        - `type: optional "service_account_actor"`

          default: service_account_actor

        - `ip_address: string`

        - `service_account_id: string`

        - `user_agent: string`

      - `ScimDirectorySyncActor object`

        - `type: optional "scim_directory_sync_actor"`

          default: scim_directory_sync_actor

        - `directory_id: string`

        - `workos_event_id: string`

        - `idp_connection_type: optional string or null`

      - `FederatedIdentityActor object`

        A federated external workload authenticated via a verified OIDC token.

        Carries the verified issuer, subject, and audience claims from the
        presented JWT.

        - `type: optional "federated_identity_actor"`

          default: federated_identity_actor

        - `issuer: string`

        - `subject: string`

        - `audience: optional array of string`

        - `ip_address: optional string or null`

        - `user_agent: optional string or null`

      - `FederatedActor object`

        An external identity asserted by a trusted provider — a cloud-provider
        gateway or a customer-registered federation issuer — acting without an
        Anthropic-provisioned account or service account.

        - `type: optional "federated_actor"`

          default: federated_actor

        - `provider: Aws or Azure or Gcp or Oidc`

          - `Aws object`

            Asserting party: the AWS account the organization is bound to.

            - `type: optional "aws"`

              default: aws

            - `account_id: string`

            - `signed_principal: string`

              The AWS-signed ARN of the IAM principal that requested the token.

          - `Azure object`

            Asserting party: the Azure subscription the organization is bound to.

            - `type: optional "azure"`

              default: azure

            - `subscription_id: string`

          - `Gcp object`

            Asserting party: the GCP project the organization is bound to.

            - `type: optional "gcp"`

              default: gcp

            - `project_number: string`

          - `Oidc object`

            Asserting party: a customer-registered OIDC federation issuer.

            - `type: optional "oidc"`

              default: oidc

            - `issuer: optional string or null`

              The federation issuer's URL. Null when the presented credential failed verification.

        - `ip_address: optional string or null`

        - `subject: optional string or null`

          The provider's verified identifier for the caller; its form depends on the provider.

        - `user_agent: optional string or null`

      - `AttestedDeviceActor object`

        An attested mobile device authenticated via Apple App Attest.

        - `type: optional "attested_device_actor"`

          default: attested_device_actor

        - `external_client_id: string`

        - `kid_hash: string`

        - `ip_address: optional string or null`

        - `user_agent: optional string or null`

    - `scope: "organization" or "personal" or "unspecified"`

      Whether the skill is the member's own or the organization's.

      - `"organization"`

      - `"personal"`

      - `"unspecified"`

    - `to_skill_version: string`

      The number of the served version after the update.

    - `trigger: "library_publish" or "manual" or "save" or "unspecified"`

      What caused the update.

      - `"library_publish"`

      - `"manual"`

      - `"save"`

      - `"unspecified"`

    - `id: optional string`

      Unique identifier for the activity e.g. 'activity_abcd1234'

    - `created_at: optional string`

      When this activity occurred.

      format: date-time

    - `from_skill_version: optional string or null`

      The number of the served version before the update; the same as to_skill_version when that version was already being served. Unset when the skill had no served version or the number could not be read.

    - `organization_id: optional string or null`

      Organization ID this activity is associated with

    - `organization_uuid: optional string or null`

      Organization UUID where the activity occurred. Null when the activity is not tied to an organization (for example, login and logout events or calls to the Compliance API).

    - `owner_user_id: optional string or null`

      The member who owns the skill; unset for an organization-owned skill.

    - `skill_id: optional string or null`

      The skill whose served version was updated.

    - `skill_name: optional string or null`

      The name of the skill whose served version was updated.

  - `ClaudeSkillVersionCreated object`

    A new version of a skill was created.

    For a skill that works as a plugin, claude_plugin_version_created is
    recorded instead.

    - `type: optional "claude_skill_version_created"`

      default: claude_skill_version_created

    - `actor: APIActor or UserActor or UnauthenticatedUserActor or 9 more`

      - `APIActor object`

        - `type: optional "api_actor"`

          default: api_actor

        - `api_key_id: string`

        - `ip_address: string`

        - `user_agent: string`

      - `UserActor object`

        - `type: optional "user_actor"`

          default: user_actor

        - `email_address: string`

          format: email

        - `ip_address: string`

        - `user_agent: string`

        - `user_id: string`

      - `UnauthenticatedUserActor object`

        - `type: optional "unauthenticated_user_actor"`

          default: unauthenticated_user_actor

        - `ip_address: string`

        - `user_agent: string`

        - `unauthenticated_email_address: optional string or null`

          format: email

      - `AnthropicActor object`

        - `type: optional "anthropic_actor"`

          default: anthropic_actor

        - `email_address: optional string or null`

          format: email

      - `SystemActor object`

        Automated background processing performed by Anthropic systems, acting
        without a user or customer credential.

        - `type: optional "system_actor"`

          default: system_actor

        - `service: optional string or null`

          Name of the automated process that performed the action, when known.

      - `AgentActor object`

        An agent acting under its own identity rather than a user's.

        - `type: optional "agent_actor"`

          default: agent_actor

        - `agent_id: string`

          The agent's ID, such as "cagt_01HX...".

      - `AdminAPIKeyActor object`

        - `type: optional "admin_api_key_actor"`

          default: admin_api_key_actor

        - `admin_api_key_id: string`

        - `ip_address: string`

        - `user_agent: string`

      - `ServiceAccountActor object`

        - `type: optional "service_account_actor"`

          default: service_account_actor

        - `ip_address: string`

        - `service_account_id: string`

        - `user_agent: string`

      - `ScimDirectorySyncActor object`

        - `type: optional "scim_directory_sync_actor"`

          default: scim_directory_sync_actor

        - `directory_id: string`

        - `workos_event_id: string`

        - `idp_connection_type: optional string or null`

      - `FederatedIdentityActor object`

        A federated external workload authenticated via a verified OIDC token.

        Carries the verified issuer, subject, and audience claims from the
        presented JWT.

        - `type: optional "federated_identity_actor"`

          default: federated_identity_actor

        - `issuer: string`

        - `subject: string`

        - `audience: optional array of string`

        - `ip_address: optional string or null`

        - `user_agent: optional string or null`

      - `FederatedActor object`

        An external identity asserted by a trusted provider — a cloud-provider
        gateway or a customer-registered federation issuer — acting without an
        Anthropic-provisioned account or service account.

        - `type: optional "federated_actor"`

          default: federated_actor

        - `provider: Aws or Azure or Gcp or Oidc`

          - `Aws object`

            Asserting party: the AWS account the organization is bound to.

            - `type: optional "aws"`

              default: aws

            - `account_id: string`

            - `signed_principal: string`

              The AWS-signed ARN of the IAM principal that requested the token.

          - `Azure object`

            Asserting party: the Azure subscription the organization is bound to.

            - `type: optional "azure"`

              default: azure

            - `subscription_id: string`

          - `Gcp object`

            Asserting party: the GCP project the organization is bound to.

            - `type: optional "gcp"`

              default: gcp

            - `project_number: string`

          - `Oidc object`

            Asserting party: a customer-registered OIDC federation issuer.

            - `type: optional "oidc"`

              default: oidc

            - `issuer: optional string or null`

              The federation issuer's URL. Null when the presented credential failed verification.

        - `ip_address: optional string or null`

        - `subject: optional string or null`

          The provider's verified identifier for the caller; its form depends on the provider.

        - `user_agent: optional string or null`

      - `AttestedDeviceActor object`

        An attested mobile device authenticated via Apple App Attest.

        - `type: optional "attested_device_actor"`

          default: attested_device_actor

        - `external_client_id: string`

        - `kid_hash: string`

        - `ip_address: optional string or null`

        - `user_agent: optional string or null`

    - `scope: "organization" or "personal" or "unspecified"`

      Whether the skill is the member's own or the organization's.

      - `"organization"`

      - `"personal"`

      - `"unspecified"`

    - `skill_version: string`

      The number of the new version.

    - `id: optional string`

      Unique identifier for the activity e.g. 'activity_abcd1234'

    - `created_at: optional string`

      When this activity occurred.

      format: date-time

    - `organization_id: optional string or null`

      Organization ID this activity is associated with

    - `organization_uuid: optional string or null`

      Organization UUID where the activity occurred. Null when the activity is not tied to an organization (for example, login and logout events or calls to the Compliance API).

    - `owner_user_id: optional string or null`

      The member who owns the skill; unset for an organization-owned skill.

    - `skill_id: optional string or null`

      The skill that gained a version.

    - `skill_name: optional string or null`

      The name of the skill that gained a version.

  - `ClaudeSurveyClosed object`

    An organization admin closed an in-app survey before its end date, ending the collection of responses; a survey that reaches its end date records no event.

    - `type: optional "claude_survey_closed"`

      default: claude_survey_closed

    - `actor: APIActor or UserActor or UnauthenticatedUserActor or 9 more`

      - `APIActor object`

        - `type: optional "api_actor"`

          default: api_actor

        - `api_key_id: string`

        - `ip_address: string`

        - `user_agent: string`

      - `UserActor object`

        - `type: optional "user_actor"`

          default: user_actor

        - `email_address: string`

          format: email

        - `ip_address: string`

        - `user_agent: string`

        - `user_id: string`

      - `UnauthenticatedUserActor object`

        - `type: optional "unauthenticated_user_actor"`

          default: unauthenticated_user_actor

        - `ip_address: string`

        - `user_agent: string`

        - `unauthenticated_email_address: optional string or null`

          format: email

      - `AnthropicActor object`

        - `type: optional "anthropic_actor"`

          default: anthropic_actor

        - `email_address: optional string or null`

          format: email

      - `SystemActor object`

        Automated background processing performed by Anthropic systems, acting
        without a user or customer credential.

        - `type: optional "system_actor"`

          default: system_actor

        - `service: optional string or null`

          Name of the automated process that performed the action, when known.

      - `AgentActor object`

        An agent acting under its own identity rather than a user's.

        - `type: optional "agent_actor"`

          default: agent_actor

        - `agent_id: string`

          The agent's ID, such as "cagt_01HX...".

      - `AdminAPIKeyActor object`

        - `type: optional "admin_api_key_actor"`

          default: admin_api_key_actor

        - `admin_api_key_id: string`

        - `ip_address: string`

        - `user_agent: string`

      - `ServiceAccountActor object`

        - `type: optional "service_account_actor"`

          default: service_account_actor

        - `ip_address: string`

        - `service_account_id: string`

        - `user_agent: string`

      - `ScimDirectorySyncActor object`

        - `type: optional "scim_directory_sync_actor"`

          default: scim_directory_sync_actor

        - `directory_id: string`

        - `workos_event_id: string`

        - `idp_connection_type: optional string or null`

      - `FederatedIdentityActor object`

        A federated external workload authenticated via a verified OIDC token.

        Carries the verified issuer, subject, and audience claims from the
        presented JWT.

        - `type: optional "federated_identity_actor"`

          default: federated_identity_actor

        - `issuer: string`

        - `subject: string`

        - `audience: optional array of string`

        - `ip_address: optional string or null`

        - `user_agent: optional string or null`

      - `FederatedActor object`

        An external identity asserted by a trusted provider — a cloud-provider
        gateway or a customer-registered federation issuer — acting without an
        Anthropic-provisioned account or service account.

        - `type: optional "federated_actor"`

          default: federated_actor

        - `provider: Aws or Azure or Gcp or Oidc`

          - `Aws object`

            Asserting party: the AWS account the organization is bound to.

            - `type: optional "aws"`

              default: aws

            - `account_id: string`

            - `signed_principal: string`

              The AWS-signed ARN of the IAM principal that requested the token.

          - `Azure object`

            Asserting party: the Azure subscription the organization is bound to.

            - `type: optional "azure"`

              default: azure

            - `subscription_id: string`

          - `Gcp object`

            Asserting party: the GCP project the organization is bound to.

            - `type: optional "gcp"`

              default: gcp

            - `project_number: string`

          - `Oidc object`

            Asserting party: a customer-registered OIDC federation issuer.

            - `type: optional "oidc"`

              default: oidc

            - `issuer: optional string or null`

              The federation issuer's URL. Null when the presented credential failed verification.

        - `ip_address: optional string or null`

        - `subject: optional string or null`

          The provider's verified identifier for the caller; its form depends on the provider.

        - `user_agent: optional string or null`

      - `AttestedDeviceActor object`

        An attested mobile device authenticated via Apple App Attest.

        - `type: optional "attested_device_actor"`

          default: attested_device_actor

        - `external_client_id: string`

        - `kid_hash: string`

        - `ip_address: optional string or null`

        - `user_agent: optional string or null`

    - `survey_id: string`

      Tagged ID of the closed survey, e.g. "srvy_01HX...".

    - `id: optional string`

      Unique identifier for the activity e.g. 'activity_abcd1234'

    - `created_at: optional string`

      When this activity occurred.

      format: date-time

    - `organization_id: optional string or null`

      Organization ID this activity is associated with

    - `organization_uuid: optional string or null`

      Organization UUID where the activity occurred. Null when the activity is not tied to an organization (for example, login and logout events or calls to the Compliance API).

  - `ClaudeSurveyCreated object`

    An organization admin launched an in-app survey to its chosen audience, opening it immediately or at a scheduled start time.

    - `type: optional "claude_survey_created"`

      default: claude_survey_created

    - `actor: APIActor or UserActor or UnauthenticatedUserActor or 9 more`

      - `APIActor object`

        - `type: optional "api_actor"`

          default: api_actor

        - `api_key_id: string`

        - `ip_address: string`

        - `user_agent: string`

      - `UserActor object`

        - `type: optional "user_actor"`

          default: user_actor

        - `email_address: string`

          format: email

        - `ip_address: string`

        - `user_agent: string`

        - `user_id: string`

      - `UnauthenticatedUserActor object`

        - `type: optional "unauthenticated_user_actor"`

          default: unauthenticated_user_actor

        - `ip_address: string`

        - `user_agent: string`

        - `unauthenticated_email_address: optional string or null`

          format: email

      - `AnthropicActor object`

        - `type: optional "anthropic_actor"`

          default: anthropic_actor

        - `email_address: optional string or null`

          format: email

      - `SystemActor object`

        Automated background processing performed by Anthropic systems, acting
        without a user or customer credential.

        - `type: optional "system_actor"`

          default: system_actor

        - `service: optional string or null`

          Name of the automated process that performed the action, when known.

      - `AgentActor object`

        An agent acting under its own identity rather than a user's.

        - `type: optional "agent_actor"`

          default: agent_actor

        - `agent_id: string`

          The agent's ID, such as "cagt_01HX...".

      - `AdminAPIKeyActor object`

        - `type: optional "admin_api_key_actor"`

          default: admin_api_key_actor

        - `admin_api_key_id: string`

        - `ip_address: string`

        - `user_agent: string`

      - `ServiceAccountActor object`

        - `type: optional "service_account_actor"`

          default: service_account_actor

        - `ip_address: string`

        - `service_account_id: string`

        - `user_agent: string`

      - `ScimDirectorySyncActor object`

        - `type: optional "scim_directory_sync_actor"`

          default: scim_directory_sync_actor

        - `directory_id: string`

        - `workos_event_id: string`

        - `idp_connection_type: optional string or null`

      - `FederatedIdentityActor object`

        A federated external workload authenticated via a verified OIDC token.

        Carries the verified issuer, subject, and audience claims from the
        presented JWT.

        - `type: optional "federated_identity_actor"`

          default: federated_identity_actor

        - `issuer: string`

        - `subject: string`

        - `audience: optional array of string`

        - `ip_address: optional string or null`

        - `user_agent: optional string or null`

      - `FederatedActor object`

        An external identity asserted by a trusted provider — a cloud-provider
        gateway or a customer-registered federation issuer — acting without an
        Anthropic-provisioned account or service account.

        - `type: optional "federated_actor"`

          default: federated_actor

        - `provider: Aws or Azure or Gcp or Oidc`

          - `Aws object`

            Asserting party: the AWS account the organization is bound to.

            - `type: optional "aws"`

              default: aws

            - `account_id: string`

            - `signed_principal: string`

              The AWS-signed ARN of the IAM principal that requested the token.

          - `Azure object`

            Asserting party: the Azure subscription the organization is bound to.

            - `type: optional "azure"`

              default: azure

            - `subscription_id: string`

          - `Gcp object`

            Asserting party: the GCP project the organization is bound to.

            - `type: optional "gcp"`

              default: gcp

            - `project_number: string`

          - `Oidc object`

            Asserting party: a customer-registered OIDC federation issuer.

            - `type: optional "oidc"`

              default: oidc

            - `issuer: optional string or null`

              The federation issuer's URL. Null when the presented credential failed verification.

        - `ip_address: optional string or null`

        - `subject: optional string or null`

          The provider's verified identifier for the caller; its form depends on the provider.

        - `user_agent: optional string or null`

      - `AttestedDeviceActor object`

        An attested mobile device authenticated via Apple App Attest.

        - `type: optional "attested_device_actor"`

          default: attested_device_actor

        - `external_client_id: string`

        - `kid_hash: string`

        - `ip_address: optional string or null`

        - `user_agent: optional string or null`

    - `all_members: boolean`

      Whether the survey was opened to every member of the organization. When false, it was opened to members who, at launch, were in any of the selected groups, departments, or cost centers.

    - `survey_id: string`

      Tagged ID of the created survey, e.g. "srvy_01HX...".

    - `id: optional string`

      Unique identifier for the activity e.g. 'activity_abcd1234'

    - `audience_cost_centers: optional array of string`

      Cost center values the admin selected, exactly as the organization's identity provider sends them through SCIM. Empty when the survey did not target by cost center.

    - `audience_departments: optional array of string`

      Department values the admin selected, exactly as the organization's identity provider sends them through SCIM. Empty when the survey did not target by department.

    - `audience_group_ids: optional array of string`

      Tagged IDs of the groups the survey was opened to, e.g. "rbac_group_01HX...".

    - `created_at: optional string`

      When this activity occurred.

      format: date-time

    - `organization_id: optional string or null`

      Organization ID this activity is associated with

    - `organization_uuid: optional string or null`

      Organization UUID where the activity occurred. Null when the activity is not tied to an organization (for example, login and logout events or calls to the Compliance API).

    - `survey_name: string`

      **Deprecated**

      Always empty: the survey's name is no longer recorded. Use `survey_id` to identify the survey.

  - `ClaudeSurveyDeleted object`

    An organization admin permanently deleted a closed in-app survey together with every response collected for it.

    - `type: optional "claude_survey_deleted"`

      default: claude_survey_deleted

    - `actor: APIActor or UserActor or UnauthenticatedUserActor or 9 more`

      - `APIActor object`

        - `type: optional "api_actor"`

          default: api_actor

        - `api_key_id: string`

        - `ip_address: string`

        - `user_agent: string`

      - `UserActor object`

        - `type: optional "user_actor"`

          default: user_actor

        - `email_address: string`

          format: email

        - `ip_address: string`

        - `user_agent: string`

        - `user_id: string`

      - `UnauthenticatedUserActor object`

        - `type: optional "unauthenticated_user_actor"`

          default: unauthenticated_user_actor

        - `ip_address: string`

        - `user_agent: string`

        - `unauthenticated_email_address: optional string or null`

          format: email

      - `AnthropicActor object`

        - `type: optional "anthropic_actor"`

          default: anthropic_actor

        - `email_address: optional string or null`

          format: email

      - `SystemActor object`

        Automated background processing performed by Anthropic systems, acting
        without a user or customer credential.

        - `type: optional "system_actor"`

          default: system_actor

        - `service: optional string or null`

          Name of the automated process that performed the action, when known.

      - `AgentActor object`

        An agent acting under its own identity rather than a user's.

        - `type: optional "agent_actor"`

          default: agent_actor

        - `agent_id: string`

          The agent's ID, such as "cagt_01HX...".

      - `AdminAPIKeyActor object`

        - `type: optional "admin_api_key_actor"`

          default: admin_api_key_actor

        - `admin_api_key_id: string`

        - `ip_address: string`

        - `user_agent: string`

      - `ServiceAccountActor object`

        - `type: optional "service_account_actor"`

          default: service_account_actor

        - `ip_address: string`

        - `service_account_id: string`

        - `user_agent: string`

      - `ScimDirectorySyncActor object`

        - `type: optional "scim_directory_sync_actor"`

          default: scim_directory_sync_actor

        - `directory_id: string`

        - `workos_event_id: string`

        - `idp_connection_type: optional string or null`

      - `FederatedIdentityActor object`

        A federated external workload authenticated via a verified OIDC token.

        Carries the verified issuer, subject, and audience claims from the
        presented JWT.

        - `type: optional "federated_identity_actor"`

          default: federated_identity_actor

        - `issuer: string`

        - `subject: string`

        - `audience: optional array of string`

        - `ip_address: optional string or null`

        - `user_agent: optional string or null`

      - `FederatedActor object`

        An external identity asserted by a trusted provider — a cloud-provider
        gateway or a customer-registered federation issuer — acting without an
        Anthropic-provisioned account or service account.

        - `type: optional "federated_actor"`

          default: federated_actor

        - `provider: Aws or Azure or Gcp or Oidc`

          - `Aws object`

            Asserting party: the AWS account the organization is bound to.

            - `type: optional "aws"`

              default: aws

            - `account_id: string`

            - `signed_principal: string`

              The AWS-signed ARN of the IAM principal that requested the token.

          - `Azure object`

            Asserting party: the Azure subscription the organization is bound to.

            - `type: optional "azure"`

              default: azure

            - `subscription_id: string`

          - `Gcp object`

            Asserting party: the GCP project the organization is bound to.

            - `type: optional "gcp"`

              default: gcp

            - `project_number: string`

          - `Oidc object`

            Asserting party: a customer-registered OIDC federation issuer.

            - `type: optional "oidc"`

              default: oidc

            - `issuer: optional string or null`

              The federation issuer's URL. Null when the presented credential failed verification.

        - `ip_address: optional string or null`

        - `subject: optional string or null`

          The provider's verified identifier for the caller; its form depends on the provider.

        - `user_agent: optional string or null`

      - `AttestedDeviceActor object`

        An attested mobile device authenticated via Apple App Attest.

        - `type: optional "attested_device_actor"`

          default: attested_device_actor

        - `external_client_id: string`

        - `kid_hash: string`

        - `ip_address: optional string or null`

        - `user_agent: optional string or null`

    - `response_count: number`

      The number of submitted responses that were deleted with the survey.

    - `survey_id: string`

      Tagged ID of the deleted survey, e.g. "srvy_01HX...".

    - `id: optional string`

      Unique identifier for the activity e.g. 'activity_abcd1234'

    - `created_at: optional string`

      When this activity occurred.

      format: date-time

    - `organization_id: optional string or null`

      Organization ID this activity is associated with

    - `organization_uuid: optional string or null`

      Organization UUID where the activity occurred. Null when the activity is not tied to an organization (for example, login and logout events or calls to the Compliance API).

  - `ClaudeSurveyResponseSubmitted object`

    A member submitted their response to an in-app survey run by their organization; the record omits the response content, and a retried submission can produce more than one record for the same response.

    - `type: optional "claude_survey_response_submitted"`

      default: claude_survey_response_submitted

    - `actor: APIActor or UserActor or UnauthenticatedUserActor or 9 more`

      - `APIActor object`

        - `type: optional "api_actor"`

          default: api_actor

        - `api_key_id: string`

        - `ip_address: string`

        - `user_agent: string`

      - `UserActor object`

        - `type: optional "user_actor"`

          default: user_actor

        - `email_address: string`

          format: email

        - `ip_address: string`

        - `user_agent: string`

        - `user_id: string`

      - `UnauthenticatedUserActor object`

        - `type: optional "unauthenticated_user_actor"`

          default: unauthenticated_user_actor

        - `ip_address: string`

        - `user_agent: string`

        - `unauthenticated_email_address: optional string or null`

          format: email

      - `AnthropicActor object`

        - `type: optional "anthropic_actor"`

          default: anthropic_actor

        - `email_address: optional string or null`

          format: email

      - `SystemActor object`

        Automated background processing performed by Anthropic systems, acting
        without a user or customer credential.

        - `type: optional "system_actor"`

          default: system_actor

        - `service: optional string or null`

          Name of the automated process that performed the action, when known.

      - `AgentActor object`

        An agent acting under its own identity rather than a user's.

        - `type: optional "agent_actor"`

          default: agent_actor

        - `agent_id: string`

          The agent's ID, such as "cagt_01HX...".

      - `AdminAPIKeyActor object`

        - `type: optional "admin_api_key_actor"`

          default: admin_api_key_actor

        - `admin_api_key_id: string`

        - `ip_address: string`

        - `user_agent: string`

      - `ServiceAccountActor object`

        - `type: optional "service_account_actor"`

          default: service_account_actor

        - `ip_address: string`

        - `service_account_id: string`

        - `user_agent: string`

      - `ScimDirectorySyncActor object`

        - `type: optional "scim_directory_sync_actor"`

          default: scim_directory_sync_actor

        - `directory_id: string`

        - `workos_event_id: string`

        - `idp_connection_type: optional string or null`

      - `FederatedIdentityActor object`

        A federated external workload authenticated via a verified OIDC token.

        Carries the verified issuer, subject, and audience claims from the
        presented JWT.

        - `type: optional "federated_identity_actor"`

          default: federated_identity_actor

        - `issuer: string`

        - `subject: string`

        - `audience: optional array of string`

        - `ip_address: optional string or null`

        - `user_agent: optional string or null`

      - `FederatedActor object`

        An external identity asserted by a trusted provider — a cloud-provider
        gateway or a customer-registered federation issuer — acting without an
        Anthropic-provisioned account or service account.

        - `type: optional "federated_actor"`

          default: federated_actor

        - `provider: Aws or Azure or Gcp or Oidc`

          - `Aws object`

            Asserting party: the AWS account the organization is bound to.

            - `type: optional "aws"`

              default: aws

            - `account_id: string`

            - `signed_principal: string`

              The AWS-signed ARN of the IAM principal that requested the token.

          - `Azure object`

            Asserting party: the Azure subscription the organization is bound to.

            - `type: optional "azure"`

              default: azure

            - `subscription_id: string`

          - `Gcp object`

            Asserting party: the GCP project the organization is bound to.

            - `type: optional "gcp"`

              default: gcp

            - `project_number: string`

          - `Oidc object`

            Asserting party: a customer-registered OIDC federation issuer.

            - `type: optional "oidc"`

              default: oidc

            - `issuer: optional string or null`

              The federation issuer's URL. Null when the presented credential failed verification.

        - `ip_address: optional string or null`

        - `subject: optional string or null`

          The provider's verified identifier for the caller; its form depends on the provider.

        - `user_agent: optional string or null`

      - `AttestedDeviceActor object`

        An attested mobile device authenticated via Apple App Attest.

        - `type: optional "attested_device_actor"`

          default: attested_device_actor

        - `external_client_id: string`

        - `kid_hash: string`

        - `ip_address: optional string or null`

        - `user_agent: optional string or null`

    - `survey_id: string`

      Tagged ID of the survey that was answered, e.g. "srvy_01HX...".

    - `id: optional string`

      Unique identifier for the activity e.g. 'activity_abcd1234'

    - `created_at: optional string`

      When this activity occurred.

      format: date-time

    - `organization_id: optional string or null`

      Organization ID this activity is associated with

    - `organization_uuid: optional string or null`

      Organization UUID where the activity occurred. Null when the activity is not tied to an organization (for example, login and logout events or calls to the Compliance API).

  - `ClaudeSurveyResponsesExported object`

    An organization admin downloaded a survey's responses as a CSV file, one row per response with the member's email address (blank if it is no longer available, for example because they left the organization), the groups, department and cost center they were invited through, the product they answered in, the submission time, and their answers.

    - `type: optional "claude_survey_responses_exported"`

      default: claude_survey_responses_exported

    - `actor: APIActor or UserActor or UnauthenticatedUserActor or 9 more`

      - `APIActor object`

        - `type: optional "api_actor"`

          default: api_actor

        - `api_key_id: string`

        - `ip_address: string`

        - `user_agent: string`

      - `UserActor object`

        - `type: optional "user_actor"`

          default: user_actor

        - `email_address: string`

          format: email

        - `ip_address: string`

        - `user_agent: string`

        - `user_id: string`

      - `UnauthenticatedUserActor object`

        - `type: optional "unauthenticated_user_actor"`

          default: unauthenticated_user_actor

        - `ip_address: string`

        - `user_agent: string`

        - `unauthenticated_email_address: optional string or null`

          format: email

      - `AnthropicActor object`

        - `type: optional "anthropic_actor"`

          default: anthropic_actor

        - `email_address: optional string or null`

          format: email

      - `SystemActor object`

        Automated background processing performed by Anthropic systems, acting
        without a user or customer credential.

        - `type: optional "system_actor"`

          default: system_actor

        - `service: optional string or null`

          Name of the automated process that performed the action, when known.

      - `AgentActor object`

        An agent acting under its own identity rather than a user's.

        - `type: optional "agent_actor"`

          default: agent_actor

        - `agent_id: string`

          The agent's ID, such as "cagt_01HX...".

      - `AdminAPIKeyActor object`

        - `type: optional "admin_api_key_actor"`

          default: admin_api_key_actor

        - `admin_api_key_id: string`

        - `ip_address: string`

        - `user_agent: string`

      - `ServiceAccountActor object`

        - `type: optional "service_account_actor"`

          default: service_account_actor

        - `ip_address: string`

        - `service_account_id: string`

        - `user_agent: string`

      - `ScimDirectorySyncActor object`

        - `type: optional "scim_directory_sync_actor"`

          default: scim_directory_sync_actor

        - `directory_id: string`

        - `workos_event_id: string`

        - `idp_connection_type: optional string or null`

      - `FederatedIdentityActor object`

        A federated external workload authenticated via a verified OIDC token.

        Carries the verified issuer, subject, and audience claims from the
        presented JWT.

        - `type: optional "federated_identity_actor"`

          default: federated_identity_actor

        - `issuer: string`

        - `subject: string`

        - `audience: optional array of string`

        - `ip_address: optional string or null`

        - `user_agent: optional string or null`

      - `FederatedActor object`

        An external identity asserted by a trusted provider — a cloud-provider
        gateway or a customer-registered federation issuer — acting without an
        Anthropic-provisioned account or service account.

        - `type: optional "federated_actor"`

          default: federated_actor

        - `provider: Aws or Azure or Gcp or Oidc`

          - `Aws object`

            Asserting party: the AWS account the organization is bound to.

            - `type: optional "aws"`

              default: aws

            - `account_id: string`

            - `signed_principal: string`

              The AWS-signed ARN of the IAM principal that requested the token.

          - `Azure object`

            Asserting party: the Azure subscription the organization is bound to.

            - `type: optional "azure"`

              default: azure

            - `subscription_id: string`

          - `Gcp object`

            Asserting party: the GCP project the organization is bound to.

            - `type: optional "gcp"`

              default: gcp

            - `project_number: string`

          - `Oidc object`

            Asserting party: a customer-registered OIDC federation issuer.

            - `type: optional "oidc"`

              default: oidc

            - `issuer: optional string or null`

              The federation issuer's URL. Null when the presented credential failed verification.

        - `ip_address: optional string or null`

        - `subject: optional string or null`

          The provider's verified identifier for the caller; its form depends on the provider.

        - `user_agent: optional string or null`

      - `AttestedDeviceActor object`

        An attested mobile device authenticated via Apple App Attest.

        - `type: optional "attested_device_actor"`

          default: attested_device_actor

        - `external_client_id: string`

        - `kid_hash: string`

        - `ip_address: optional string or null`

        - `user_agent: optional string or null`

    - `response_count: number`

      The number of submitted responses included in the export.

    - `survey_id: string`

      Tagged ID of the exported survey, e.g. "srvy_01HX...".

    - `id: optional string`

      Unique identifier for the activity e.g. 'activity_abcd1234'

    - `created_at: optional string`

      When this activity occurred.

      format: date-time

    - `organization_id: optional string or null`

      Organization ID this activity is associated with

    - `organization_uuid: optional string or null`

      Organization UUID where the activity occurred. Null when the activity is not tied to an organization (for example, login and logout events or calls to the Compliance API).

  - `ClaudeUserSeatTierUpdated object`

    An organization member's seat tier was changed. A null `previous_seat_tier` means the member previously had no seat assigned; a null `current_seat_tier` means the seat was removed.

    - `type: optional "claude_user_seat_tier_updated"`

      default: claude_user_seat_tier_updated

    - `actor: APIActor or UserActor or UnauthenticatedUserActor or 9 more`

      - `APIActor object`

        - `type: optional "api_actor"`

          default: api_actor

        - `api_key_id: string`

        - `ip_address: string`

        - `user_agent: string`

      - `UserActor object`

        - `type: optional "user_actor"`

          default: user_actor

        - `email_address: string`

          format: email

        - `ip_address: string`

        - `user_agent: string`

        - `user_id: string`

      - `UnauthenticatedUserActor object`

        - `type: optional "unauthenticated_user_actor"`

          default: unauthenticated_user_actor

        - `ip_address: string`

        - `user_agent: string`

        - `unauthenticated_email_address: optional string or null`

          format: email

      - `AnthropicActor object`

        - `type: optional "anthropic_actor"`

          default: anthropic_actor

        - `email_address: optional string or null`

          format: email

      - `SystemActor object`

        Automated background processing performed by Anthropic systems, acting
        without a user or customer credential.

        - `type: optional "system_actor"`

          default: system_actor

        - `service: optional string or null`

          Name of the automated process that performed the action, when known.

      - `AgentActor object`

        An agent acting under its own identity rather than a user's.

        - `type: optional "agent_actor"`

          default: agent_actor

        - `agent_id: string`

          The agent's ID, such as "cagt_01HX...".

      - `AdminAPIKeyActor object`

        - `type: optional "admin_api_key_actor"`

          default: admin_api_key_actor

        - `admin_api_key_id: string`

        - `ip_address: string`

        - `user_agent: string`

      - `ServiceAccountActor object`

        - `type: optional "service_account_actor"`

          default: service_account_actor

        - `ip_address: string`

        - `service_account_id: string`

        - `user_agent: string`

      - `ScimDirectorySyncActor object`

        - `type: optional "scim_directory_sync_actor"`

          default: scim_directory_sync_actor

        - `directory_id: string`

        - `workos_event_id: string`

        - `idp_connection_type: optional string or null`

      - `FederatedIdentityActor object`

        A federated external workload authenticated via a verified OIDC token.

        Carries the verified issuer, subject, and audience claims from the
        presented JWT.

        - `type: optional "federated_identity_actor"`

          default: federated_identity_actor

        - `issuer: string`

        - `subject: string`

        - `audience: optional array of string`

        - `ip_address: optional string or null`

        - `user_agent: optional string or null`

      - `FederatedActor object`

        An external identity asserted by a trusted provider — a cloud-provider
        gateway or a customer-registered federation issuer — acting without an
        Anthropic-provisioned account or service account.

        - `type: optional "federated_actor"`

          default: federated_actor

        - `provider: Aws or Azure or Gcp or Oidc`

          - `Aws object`

            Asserting party: the AWS account the organization is bound to.

            - `type: optional "aws"`

              default: aws

            - `account_id: string`

            - `signed_principal: string`

              The AWS-signed ARN of the IAM principal that requested the token.

          - `Azure object`

            Asserting party: the Azure subscription the organization is bound to.

            - `type: optional "azure"`

              default: azure

            - `subscription_id: string`

          - `Gcp object`

            Asserting party: the GCP project the organization is bound to.

            - `type: optional "gcp"`

              default: gcp

            - `project_number: string`

          - `Oidc object`

            Asserting party: a customer-registered OIDC federation issuer.

            - `type: optional "oidc"`

              default: oidc

            - `issuer: optional string or null`

              The federation issuer's URL. Null when the presented credential failed verification.

        - `ip_address: optional string or null`

        - `subject: optional string or null`

          The provider's verified identifier for the caller; its form depends on the provider.

        - `user_agent: optional string or null`

      - `AttestedDeviceActor object`

        An attested mobile device authenticated via Apple App Attest.

        - `type: optional "attested_device_actor"`

          default: attested_device_actor

        - `external_client_id: string`

        - `kid_hash: string`

        - `ip_address: optional string or null`

        - `user_agent: optional string or null`

    - `user_email: string`

      Email address of the member at the time of the change.

    - `user_id: string`

      Tagged ID of the member whose seat tier changed.

    - `id: optional string`

      Unique identifier for the activity e.g. 'activity_abcd1234'

    - `created_at: optional string`

      When this activity occurred.

      format: date-time

    - `current_seat_tier: optional string or null`

      The member's seat tier after this change, or null if the seat was removed.

    - `organization_id: optional string or null`

      Organization ID this activity is associated with

    - `organization_uuid: optional string or null`

      Organization UUID where the activity occurred. Null when the activity is not tied to an organization (for example, login and logout events or calls to the Compliance API).

    - `previous_seat_tier: optional string or null`

      The member's seat tier before this change, or null if no seat was assigned.

  - `CliPluginExecPolicyUpdated object`

    Admin set or cleared the per-op permission ceiling for a plugin CLI.

    - `type: optional "cli_plugin_exec_policy_updated"`

      default: cli_plugin_exec_policy_updated

    - `actor: APIActor or UserActor or UnauthenticatedUserActor or 9 more`

      - `APIActor object`

        - `type: optional "api_actor"`

          default: api_actor

        - `api_key_id: string`

        - `ip_address: string`

        - `user_agent: string`

      - `UserActor object`

        - `type: optional "user_actor"`

          default: user_actor

        - `email_address: string`

          format: email

        - `ip_address: string`

        - `user_agent: string`

        - `user_id: string`

      - `UnauthenticatedUserActor object`

        - `type: optional "unauthenticated_user_actor"`

          default: unauthenticated_user_actor

        - `ip_address: string`

        - `user_agent: string`

        - `unauthenticated_email_address: optional string or null`

          format: email

      - `AnthropicActor object`

        - `type: optional "anthropic_actor"`

          default: anthropic_actor

        - `email_address: optional string or null`

          format: email

      - `SystemActor object`

        Automated background processing performed by Anthropic systems, acting
        without a user or customer credential.

        - `type: optional "system_actor"`

          default: system_actor

        - `service: optional string or null`

          Name of the automated process that performed the action, when known.

      - `AgentActor object`

        An agent acting under its own identity rather than a user's.

        - `type: optional "agent_actor"`

          default: agent_actor

        - `agent_id: string`

          The agent's ID, such as "cagt_01HX...".

      - `AdminAPIKeyActor object`

        - `type: optional "admin_api_key_actor"`

          default: admin_api_key_actor

        - `admin_api_key_id: string`

        - `ip_address: string`

        - `user_agent: string`

      - `ServiceAccountActor object`

        - `type: optional "service_account_actor"`

          default: service_account_actor

        - `ip_address: string`

        - `service_account_id: string`

        - `user_agent: string`

      - `ScimDirectorySyncActor object`

        - `type: optional "scim_directory_sync_actor"`

          default: scim_directory_sync_actor

        - `directory_id: string`

        - `workos_event_id: string`

        - `idp_connection_type: optional string or null`

      - `FederatedIdentityActor object`

        A federated external workload authenticated via a verified OIDC token.

        Carries the verified issuer, subject, and audience claims from the
        presented JWT.

        - `type: optional "federated_identity_actor"`

          default: federated_identity_actor

        - `issuer: string`

        - `subject: string`

        - `audience: optional array of string`

        - `ip_address: optional string or null`

        - `user_agent: optional string or null`

      - `FederatedActor object`

        An external identity asserted by a trusted provider — a cloud-provider
        gateway or a customer-registered federation issuer — acting without an
        Anthropic-provisioned account or service account.

        - `type: optional "federated_actor"`

          default: federated_actor

        - `provider: Aws or Azure or Gcp or Oidc`

          - `Aws object`

            Asserting party: the AWS account the organization is bound to.

            - `type: optional "aws"`

              default: aws

            - `account_id: string`

            - `signed_principal: string`

              The AWS-signed ARN of the IAM principal that requested the token.

          - `Azure object`

            Asserting party: the Azure subscription the organization is bound to.

            - `type: optional "azure"`

              default: azure

            - `subscription_id: string`

          - `Gcp object`

            Asserting party: the GCP project the organization is bound to.

            - `type: optional "gcp"`

              default: gcp

            - `project_number: string`

          - `Oidc object`

            Asserting party: a customer-registered OIDC federation issuer.

            - `type: optional "oidc"`

              default: oidc

            - `issuer: optional string or null`

              The federation issuer's URL. Null when the presented credential failed verification.

        - `ip_address: optional string or null`

        - `subject: optional string or null`

          The provider's verified identifier for the caller; its form depends on the provider.

        - `user_agent: optional string or null`

      - `AttestedDeviceActor object`

        An attested mobile device authenticated via Apple App Attest.

        - `type: optional "attested_device_actor"`

          default: attested_device_actor

        - `external_client_id: string`

        - `kid_hash: string`

        - `ip_address: optional string or null`

        - `user_agent: optional string or null`

    - `cli_name: string`

      CLI name as declared by the plugin manifest

    - `marketplace_id: string`

      Marketplace ID owning the plugin

    - `op_name: string`

      Op name (or '*' for the per-CLI default)

    - `plugin_id: string`

      Plugin ID resolved from the URL

    - `plugin_name: string`

      Plugin name within its marketplace

    - `id: optional string`

      Unique identifier for the activity e.g. 'activity_abcd1234'

    - `created_at: optional string`

      When this activity occurred.

      format: date-time

    - `max_permission: optional string or null`

      New max_permission value ('allow' | 'ask' | 'blocked'), or null when cleared

    - `organization_id: optional string or null`

      Organization ID this activity is associated with

    - `organization_uuid: optional string or null`

      Organization UUID where the activity occurred. Null when the activity is not tied to an organization (for example, login and logout events or calls to the Compliance API).

    - `previous_max_permission: optional string or null`

      Max permission the op had before this change ('allow' | 'ask' | 'blocked'), or null when no policy existed for the op

  - `ClaudeCommandCreated object`

    Command was created.

    - `type: optional "claude_command_created"`

      default: claude_command_created

    - `actor: APIActor or UserActor or UnauthenticatedUserActor or 9 more`

      - `APIActor object`

        - `type: optional "api_actor"`

          default: api_actor

        - `api_key_id: string`

        - `ip_address: string`

        - `user_agent: string`

      - `UserActor object`

        - `type: optional "user_actor"`

          default: user_actor

        - `email_address: string`

          format: email

        - `ip_address: string`

        - `user_agent: string`

        - `user_id: string`

      - `UnauthenticatedUserActor object`

        - `type: optional "unauthenticated_user_actor"`

          default: unauthenticated_user_actor

        - `ip_address: string`

        - `user_agent: string`

        - `unauthenticated_email_address: optional string or null`

          format: email

      - `AnthropicActor object`

        - `type: optional "anthropic_actor"`

          default: anthropic_actor

        - `email_address: optional string or null`

          format: email

      - `SystemActor object`

        Automated background processing performed by Anthropic systems, acting
        without a user or customer credential.

        - `type: optional "system_actor"`

          default: system_actor

        - `service: optional string or null`

          Name of the automated process that performed the action, when known.

      - `AgentActor object`

        An agent acting under its own identity rather than a user's.

        - `type: optional "agent_actor"`

          default: agent_actor

        - `agent_id: string`

          The agent's ID, such as "cagt_01HX...".

      - `AdminAPIKeyActor object`

        - `type: optional "admin_api_key_actor"`

          default: admin_api_key_actor

        - `admin_api_key_id: string`

        - `ip_address: string`

        - `user_agent: string`

      - `ServiceAccountActor object`

        - `type: optional "service_account_actor"`

          default: service_account_actor

        - `ip_address: string`

        - `service_account_id: string`

        - `user_agent: string`

      - `ScimDirectorySyncActor object`

        - `type: optional "scim_directory_sync_actor"`

          default: scim_directory_sync_actor

        - `directory_id: string`

        - `workos_event_id: string`

        - `idp_connection_type: optional string or null`

      - `FederatedIdentityActor object`

        A federated external workload authenticated via a verified OIDC token.

        Carries the verified issuer, subject, and audience claims from the
        presented JWT.

        - `type: optional "federated_identity_actor"`

          default: federated_identity_actor

        - `issuer: string`

        - `subject: string`

        - `audience: optional array of string`

        - `ip_address: optional string or null`

        - `user_agent: optional string or null`

      - `FederatedActor object`

        An external identity asserted by a trusted provider — a cloud-provider
        gateway or a customer-registered federation issuer — acting without an
        Anthropic-provisioned account or service account.

        - `type: optional "federated_actor"`

          default: federated_actor

        - `provider: Aws or Azure or Gcp or Oidc`

          - `Aws object`

            Asserting party: the AWS account the organization is bound to.

            - `type: optional "aws"`

              default: aws

            - `account_id: string`

            - `signed_principal: string`

              The AWS-signed ARN of the IAM principal that requested the token.

          - `Azure object`

            Asserting party: the Azure subscription the organization is bound to.

            - `type: optional "azure"`

              default: azure

            - `subscription_id: string`

          - `Gcp object`

            Asserting party: the GCP project the organization is bound to.

            - `type: optional "gcp"`

              default: gcp

            - `project_number: string`

          - `Oidc object`

            Asserting party: a customer-registered OIDC federation issuer.

            - `type: optional "oidc"`

              default: oidc

            - `issuer: optional string or null`

              The federation issuer's URL. Null when the presented credential failed verification.

        - `ip_address: optional string or null`

        - `subject: optional string or null`

          The provider's verified identifier for the caller; its form depends on the provider.

        - `user_agent: optional string or null`

      - `AttestedDeviceActor object`

        An attested mobile device authenticated via Apple App Attest.

        - `type: optional "attested_device_actor"`

          default: attested_device_actor

        - `external_client_id: string`

        - `kid_hash: string`

        - `ip_address: optional string or null`

        - `user_agent: optional string or null`

    - `id: optional string`

      Unique identifier for the activity e.g. 'activity_abcd1234'

    - `command_id: optional string or null`

    - `command_name: optional string or null`

    - `created_at: optional string`

      When this activity occurred.

      format: date-time

    - `organization_id: optional string or null`

      Organization ID this activity is associated with

    - `organization_uuid: optional string or null`

      Organization UUID where the activity occurred. Null when the activity is not tied to an organization (for example, login and logout events or calls to the Compliance API).

  - `ClaudeCommandDeleted object`

    Command was deleted.

    - `type: optional "claude_command_deleted"`

      default: claude_command_deleted

    - `actor: APIActor or UserActor or UnauthenticatedUserActor or 9 more`

      - `APIActor object`

        - `type: optional "api_actor"`

          default: api_actor

        - `api_key_id: string`

        - `ip_address: string`

        - `user_agent: string`

      - `UserActor object`

        - `type: optional "user_actor"`

          default: user_actor

        - `email_address: string`

          format: email

        - `ip_address: string`

        - `user_agent: string`

        - `user_id: string`

      - `UnauthenticatedUserActor object`

        - `type: optional "unauthenticated_user_actor"`

          default: unauthenticated_user_actor

        - `ip_address: string`

        - `user_agent: string`

        - `unauthenticated_email_address: optional string or null`

          format: email

      - `AnthropicActor object`

        - `type: optional "anthropic_actor"`

          default: anthropic_actor

        - `email_address: optional string or null`

          format: email

      - `SystemActor object`

        Automated background processing performed by Anthropic systems, acting
        without a user or customer credential.

        - `type: optional "system_actor"`

          default: system_actor

        - `service: optional string or null`

          Name of the automated process that performed the action, when known.

      - `AgentActor object`

        An agent acting under its own identity rather than a user's.

        - `type: optional "agent_actor"`

          default: agent_actor

        - `agent_id: string`

          The agent's ID, such as "cagt_01HX...".

      - `AdminAPIKeyActor object`

        - `type: optional "admin_api_key_actor"`

          default: admin_api_key_actor

        - `admin_api_key_id: string`

        - `ip_address: string`

        - `user_agent: string`

      - `ServiceAccountActor object`

        - `type: optional "service_account_actor"`

          default: service_account_actor

        - `ip_address: string`

        - `service_account_id: string`

        - `user_agent: string`

      - `ScimDirectorySyncActor object`

        - `type: optional "scim_directory_sync_actor"`

          default: scim_directory_sync_actor

        - `directory_id: string`

        - `workos_event_id: string`

        - `idp_connection_type: optional string or null`

      - `FederatedIdentityActor object`

        A federated external workload authenticated via a verified OIDC token.

        Carries the verified issuer, subject, and audience claims from the
        presented JWT.

        - `type: optional "federated_identity_actor"`

          default: federated_identity_actor

        - `issuer: string`

        - `subject: string`

        - `audience: optional array of string`

        - `ip_address: optional string or null`

        - `user_agent: optional string or null`

      - `FederatedActor object`

        An external identity asserted by a trusted provider — a cloud-provider
        gateway or a customer-registered federation issuer — acting without an
        Anthropic-provisioned account or service account.

        - `type: optional "federated_actor"`

          default: federated_actor

        - `provider: Aws or Azure or Gcp or Oidc`

          - `Aws object`

            Asserting party: the AWS account the organization is bound to.

            - `type: optional "aws"`

              default: aws

            - `account_id: string`

            - `signed_principal: string`

              The AWS-signed ARN of the IAM principal that requested the token.

          - `Azure object`

            Asserting party: the Azure subscription the organization is bound to.

            - `type: optional "azure"`

              default: azure

            - `subscription_id: string`

          - `Gcp object`

            Asserting party: the GCP project the organization is bound to.

            - `type: optional "gcp"`

              default: gcp

            - `project_number: string`

          - `Oidc object`

            Asserting party: a customer-registered OIDC federation issuer.

            - `type: optional "oidc"`

              default: oidc

            - `issuer: optional string or null`

              The federation issuer's URL. Null when the presented credential failed verification.

        - `ip_address: optional string or null`

        - `subject: optional string or null`

          The provider's verified identifier for the caller; its form depends on the provider.

        - `user_agent: optional string or null`

      - `AttestedDeviceActor object`

        An attested mobile device authenticated via Apple App Attest.

        - `type: optional "attested_device_actor"`

          default: attested_device_actor

        - `external_client_id: string`

        - `kid_hash: string`

        - `ip_address: optional string or null`

        - `user_agent: optional string or null`

    - `id: optional string`

      Unique identifier for the activity e.g. 'activity_abcd1234'

    - `command_id: optional string or null`

    - `command_name: optional string or null`

    - `created_at: optional string`

      When this activity occurred.

      format: date-time

    - `organization_id: optional string or null`

      Organization ID this activity is associated with

    - `organization_uuid: optional string or null`

      Organization UUID where the activity occurred. Null when the activity is not tied to an organization (for example, login and logout events or calls to the Compliance API).

  - `ClaudeCommandReplaced object`

    Command was replaced.

    - `type: optional "claude_command_replaced"`

      default: claude_command_replaced

    - `actor: APIActor or UserActor or UnauthenticatedUserActor or 9 more`

      - `APIActor object`

        - `type: optional "api_actor"`

          default: api_actor

        - `api_key_id: string`

        - `ip_address: string`

        - `user_agent: string`

      - `UserActor object`

        - `type: optional "user_actor"`

          default: user_actor

        - `email_address: string`

          format: email

        - `ip_address: string`

        - `user_agent: string`

        - `user_id: string`

      - `UnauthenticatedUserActor object`

        - `type: optional "unauthenticated_user_actor"`

          default: unauthenticated_user_actor

        - `ip_address: string`

        - `user_agent: string`

        - `unauthenticated_email_address: optional string or null`

          format: email

      - `AnthropicActor object`

        - `type: optional "anthropic_actor"`

          default: anthropic_actor

        - `email_address: optional string or null`

          format: email

      - `SystemActor object`

        Automated background processing performed by Anthropic systems, acting
        without a user or customer credential.

        - `type: optional "system_actor"`

          default: system_actor

        - `service: optional string or null`

          Name of the automated process that performed the action, when known.

      - `AgentActor object`

        An agent acting under its own identity rather than a user's.

        - `type: optional "agent_actor"`

          default: agent_actor

        - `agent_id: string`

          The agent's ID, such as "cagt_01HX...".

      - `AdminAPIKeyActor object`

        - `type: optional "admin_api_key_actor"`

          default: admin_api_key_actor

        - `admin_api_key_id: string`

        - `ip_address: string`

        - `user_agent: string`

      - `ServiceAccountActor object`

        - `type: optional "service_account_actor"`

          default: service_account_actor

        - `ip_address: string`

        - `service_account_id: string`

        - `user_agent: string`

      - `ScimDirectorySyncActor object`

        - `type: optional "scim_directory_sync_actor"`

          default: scim_directory_sync_actor

        - `directory_id: string`

        - `workos_event_id: string`

        - `idp_connection_type: optional string or null`

      - `FederatedIdentityActor object`

        A federated external workload authenticated via a verified OIDC token.

        Carries the verified issuer, subject, and audience claims from the
        presented JWT.

        - `type: optional "federated_identity_actor"`

          default: federated_identity_actor

        - `issuer: string`

        - `subject: string`

        - `audience: optional array of string`

        - `ip_address: optional string or null`

        - `user_agent: optional string or null`

      - `FederatedActor object`

        An external identity asserted by a trusted provider — a cloud-provider
        gateway or a customer-registered federation issuer — acting without an
        Anthropic-provisioned account or service account.

        - `type: optional "federated_actor"`

          default: federated_actor

        - `provider: Aws or Azure or Gcp or Oidc`

          - `Aws object`

            Asserting party: the AWS account the organization is bound to.

            - `type: optional "aws"`

              default: aws

            - `account_id: string`

            - `signed_principal: string`

              The AWS-signed ARN of the IAM principal that requested the token.

          - `Azure object`

            Asserting party: the Azure subscription the organization is bound to.

            - `type: optional "azure"`

              default: azure

            - `subscription_id: string`

          - `Gcp object`

            Asserting party: the GCP project the organization is bound to.

            - `type: optional "gcp"`

              default: gcp

            - `project_number: string`

          - `Oidc object`

            Asserting party: a customer-registered OIDC federation issuer.

            - `type: optional "oidc"`

              default: oidc

            - `issuer: optional string or null`

              The federation issuer's URL. Null when the presented credential failed verification.

        - `ip_address: optional string or null`

        - `subject: optional string or null`

          The provider's verified identifier for the caller; its form depends on the provider.

        - `user_agent: optional string or null`

      - `AttestedDeviceActor object`

        An attested mobile device authenticated via Apple App Attest.

        - `type: optional "attested_device_actor"`

          default: attested_device_actor

        - `external_client_id: string`

        - `kid_hash: string`

        - `ip_address: optional string or null`

        - `user_agent: optional string or null`

    - `id: optional string`

      Unique identifier for the activity e.g. 'activity_abcd1234'

    - `command_id: optional string or null`

    - `command_name: optional string or null`

    - `created_at: optional string`

      When this activity occurred.

      format: date-time

    - `organization_id: optional string or null`

      Organization ID this activity is associated with

    - `organization_uuid: optional string or null`

      Organization UUID where the activity occurred. Null when the activity is not tied to an organization (for example, login and logout events or calls to the Compliance API).

  - `ComplianceAPIAccessed object`

    Logging event auto-generated for each compliance API request.

    - `type: optional "compliance_api_accessed"`

      default: compliance_api_accessed

    - `actor: APIActor or UserActor or UnauthenticatedUserActor or 9 more`

      - `APIActor object`

        - `type: optional "api_actor"`

          default: api_actor

        - `api_key_id: string`

        - `ip_address: string`

        - `user_agent: string`

      - `UserActor object`

        - `type: optional "user_actor"`

          default: user_actor

        - `email_address: string`

          format: email

        - `ip_address: string`

        - `user_agent: string`

        - `user_id: string`

      - `UnauthenticatedUserActor object`

        - `type: optional "unauthenticated_user_actor"`

          default: unauthenticated_user_actor

        - `ip_address: string`

        - `user_agent: string`

        - `unauthenticated_email_address: optional string or null`

          format: email

      - `AnthropicActor object`

        - `type: optional "anthropic_actor"`

          default: anthropic_actor

        - `email_address: optional string or null`

          format: email

      - `SystemActor object`

        Automated background processing performed by Anthropic systems, acting
        without a user or customer credential.

        - `type: optional "system_actor"`

          default: system_actor

        - `service: optional string or null`

          Name of the automated process that performed the action, when known.

      - `AgentActor object`

        An agent acting under its own identity rather than a user's.

        - `type: optional "agent_actor"`

          default: agent_actor

        - `agent_id: string`

          The agent's ID, such as "cagt_01HX...".

      - `AdminAPIKeyActor object`

        - `type: optional "admin_api_key_actor"`

          default: admin_api_key_actor

        - `admin_api_key_id: string`

        - `ip_address: string`

        - `user_agent: string`

      - `ServiceAccountActor object`

        - `type: optional "service_account_actor"`

          default: service_account_actor

        - `ip_address: string`

        - `service_account_id: string`

        - `user_agent: string`

      - `ScimDirectorySyncActor object`

        - `type: optional "scim_directory_sync_actor"`

          default: scim_directory_sync_actor

        - `directory_id: string`

        - `workos_event_id: string`

        - `idp_connection_type: optional string or null`

      - `FederatedIdentityActor object`

        A federated external workload authenticated via a verified OIDC token.

        Carries the verified issuer, subject, and audience claims from the
        presented JWT.

        - `type: optional "federated_identity_actor"`

          default: federated_identity_actor

        - `issuer: string`

        - `subject: string`

        - `audience: optional array of string`

        - `ip_address: optional string or null`

        - `user_agent: optional string or null`

      - `FederatedActor object`

        An external identity asserted by a trusted provider — a cloud-provider
        gateway or a customer-registered federation issuer — acting without an
        Anthropic-provisioned account or service account.

        - `type: optional "federated_actor"`

          default: federated_actor

        - `provider: Aws or Azure or Gcp or Oidc`

          - `Aws object`

            Asserting party: the AWS account the organization is bound to.

            - `type: optional "aws"`

              default: aws

            - `account_id: string`

            - `signed_principal: string`

              The AWS-signed ARN of the IAM principal that requested the token.

          - `Azure object`

            Asserting party: the Azure subscription the organization is bound to.

            - `type: optional "azure"`

              default: azure

            - `subscription_id: string`

          - `Gcp object`

            Asserting party: the GCP project the organization is bound to.

            - `type: optional "gcp"`

              default: gcp

            - `project_number: string`

          - `Oidc object`

            Asserting party: a customer-registered OIDC federation issuer.

            - `type: optional "oidc"`

              default: oidc

            - `issuer: optional string or null`

              The federation issuer's URL. Null when the presented credential failed verification.

        - `ip_address: optional string or null`

        - `subject: optional string or null`

          The provider's verified identifier for the caller; its form depends on the provider.

        - `user_agent: optional string or null`

      - `AttestedDeviceActor object`

        An attested mobile device authenticated via Apple App Attest.

        - `type: optional "attested_device_actor"`

          default: attested_device_actor

        - `external_client_id: string`

        - `kid_hash: string`

        - `ip_address: optional string or null`

        - `user_agent: optional string or null`

    - `request_id: string`

      Identifier of the request, as returned in the response's request-id header

    - `request_method: "DELETE" or "GET" or "POST" or 2 more`

      HTTP method of the request

      - `"DELETE"`

      - `"GET"`

      - `"POST"`

      - `"PUT"`

      - `"unspecified"`

    - `status_code: number`

      HTTP status code

    - `url: string`

      Full URL that was requested, including any query string. A generated file's ID is replaced with `claude_gen_file_redacted.{chat ID}.{hash}`, where the hash is the hex SHA-256 of the whole `claude_gen_file_` ID. The hash, or both parts, are left out when they cannot be read from the ID that was sent.

    - `id: optional string`

      Unique identifier for the activity e.g. 'activity_abcd1234'

    - `created_at: optional string`

      When this activity occurred.

      format: date-time

    - `organization_id: optional string or null`

      Organization ID this activity is associated with

    - `organization_uuid: optional string or null`

      Organization UUID where the activity occurred. Null when the activity is not tied to an organization (for example, login and logout events or calls to the Compliance API).

    - `request_body: optional string or null`

      Serialized JSON request body

  - `ComplianceReviewCaseResponded object`

    A customer's response closed a review case through the Compliance API.

    - `type: optional "compliance_review_case_responded"`

      default: compliance_review_case_responded

    - `actor: APIActor or UserActor or UnauthenticatedUserActor or 9 more`

      - `APIActor object`

        - `type: optional "api_actor"`

          default: api_actor

        - `api_key_id: string`

        - `ip_address: string`

        - `user_agent: string`

      - `UserActor object`

        - `type: optional "user_actor"`

          default: user_actor

        - `email_address: string`

          format: email

        - `ip_address: string`

        - `user_agent: string`

        - `user_id: string`

      - `UnauthenticatedUserActor object`

        - `type: optional "unauthenticated_user_actor"`

          default: unauthenticated_user_actor

        - `ip_address: string`

        - `user_agent: string`

        - `unauthenticated_email_address: optional string or null`

          format: email

      - `AnthropicActor object`

        - `type: optional "anthropic_actor"`

          default: anthropic_actor

        - `email_address: optional string or null`

          format: email

      - `SystemActor object`

        Automated background processing performed by Anthropic systems, acting
        without a user or customer credential.

        - `type: optional "system_actor"`

          default: system_actor

        - `service: optional string or null`

          Name of the automated process that performed the action, when known.

      - `AgentActor object`

        An agent acting under its own identity rather than a user's.

        - `type: optional "agent_actor"`

          default: agent_actor

        - `agent_id: string`

          The agent's ID, such as "cagt_01HX...".

      - `AdminAPIKeyActor object`

        - `type: optional "admin_api_key_actor"`

          default: admin_api_key_actor

        - `admin_api_key_id: string`

        - `ip_address: string`

        - `user_agent: string`

      - `ServiceAccountActor object`

        - `type: optional "service_account_actor"`

          default: service_account_actor

        - `ip_address: string`

        - `service_account_id: string`

        - `user_agent: string`

      - `ScimDirectorySyncActor object`

        - `type: optional "scim_directory_sync_actor"`

          default: scim_directory_sync_actor

        - `directory_id: string`

        - `workos_event_id: string`

        - `idp_connection_type: optional string or null`

      - `FederatedIdentityActor object`

        A federated external workload authenticated via a verified OIDC token.

        Carries the verified issuer, subject, and audience claims from the
        presented JWT.

        - `type: optional "federated_identity_actor"`

          default: federated_identity_actor

        - `issuer: string`

        - `subject: string`

        - `audience: optional array of string`

        - `ip_address: optional string or null`

        - `user_agent: optional string or null`

      - `FederatedActor object`

        An external identity asserted by a trusted provider — a cloud-provider
        gateway or a customer-registered federation issuer — acting without an
        Anthropic-provisioned account or service account.

        - `type: optional "federated_actor"`

          default: federated_actor

        - `provider: Aws or Azure or Gcp or Oidc`

          - `Aws object`

            Asserting party: the AWS account the organization is bound to.

            - `type: optional "aws"`

              default: aws

            - `account_id: string`

            - `signed_principal: string`

              The AWS-signed ARN of the IAM principal that requested the token.

          - `Azure object`

            Asserting party: the Azure subscription the organization is bound to.

            - `type: optional "azure"`

              default: azure

            - `subscription_id: string`

          - `Gcp object`

            Asserting party: the GCP project the organization is bound to.

            - `type: optional "gcp"`

              default: gcp

            - `project_number: string`

          - `Oidc object`

            Asserting party: a customer-registered OIDC federation issuer.

            - `type: optional "oidc"`

              default: oidc

            - `issuer: optional string or null`

              The federation issuer's URL. Null when the presented credential failed verification.

        - `ip_address: optional string or null`

        - `subject: optional string or null`

          The provider's verified identifier for the caller; its form depends on the provider.

        - `user_agent: optional string or null`

      - `AttestedDeviceActor object`

        An attested mobile device authenticated via Apple App Attest.

        - `type: optional "attested_device_actor"`

          default: attested_device_actor

        - `external_client_id: string`

        - `kid_hash: string`

        - `ip_address: optional string or null`

        - `user_agent: optional string or null`

    - `case_id: string`

      ID of the review case that the response closed, prefixed `rvc_`.

    - `id: optional string`

      Unique identifier for the activity e.g. 'activity_abcd1234'

    - `created_at: optional string`

      When this activity occurred.

      format: date-time

    - `determination: optional "no_violation" or "unspecified" or "violation" or null`

      The customer's conclusion on the case as a whole, or null when the response has none.

      - `"no_violation"`

      - `"unspecified"`

      - `"violation"`

    - `organization_id: optional string or null`

      Organization ID this activity is associated with

    - `organization_uuid: optional string or null`

      Organization UUID where the activity occurred. Null when the activity is not tied to an organization (for example, login and logout events or calls to the Compliance API).

  - `CoworkSessionUpdated object`

    A Cowork session was updated.

    - `type: optional "cowork_session_updated"`

      default: cowork_session_updated

    - `actor: APIActor or UserActor or UnauthenticatedUserActor or 9 more`

      - `APIActor object`

        - `type: optional "api_actor"`

          default: api_actor

        - `api_key_id: string`

        - `ip_address: string`

        - `user_agent: string`

      - `UserActor object`

        - `type: optional "user_actor"`

          default: user_actor

        - `email_address: string`

          format: email

        - `ip_address: string`

        - `user_agent: string`

        - `user_id: string`

      - `UnauthenticatedUserActor object`

        - `type: optional "unauthenticated_user_actor"`

          default: unauthenticated_user_actor

        - `ip_address: string`

        - `user_agent: string`

        - `unauthenticated_email_address: optional string or null`

          format: email

      - `AnthropicActor object`

        - `type: optional "anthropic_actor"`

          default: anthropic_actor

        - `email_address: optional string or null`

          format: email

      - `SystemActor object`

        Automated background processing performed by Anthropic systems, acting
        without a user or customer credential.

        - `type: optional "system_actor"`

          default: system_actor

        - `service: optional string or null`

          Name of the automated process that performed the action, when known.

      - `AgentActor object`

        An agent acting under its own identity rather than a user's.

        - `type: optional "agent_actor"`

          default: agent_actor

        - `agent_id: string`

          The agent's ID, such as "cagt_01HX...".

      - `AdminAPIKeyActor object`

        - `type: optional "admin_api_key_actor"`

          default: admin_api_key_actor

        - `admin_api_key_id: string`

        - `ip_address: string`

        - `user_agent: string`

      - `ServiceAccountActor object`

        - `type: optional "service_account_actor"`

          default: service_account_actor

        - `ip_address: string`

        - `service_account_id: string`

        - `user_agent: string`

      - `ScimDirectorySyncActor object`

        - `type: optional "scim_directory_sync_actor"`

          default: scim_directory_sync_actor

        - `directory_id: string`

        - `workos_event_id: string`

        - `idp_connection_type: optional string or null`

      - `FederatedIdentityActor object`

        A federated external workload authenticated via a verified OIDC token.

        Carries the verified issuer, subject, and audience claims from the
        presented JWT.

        - `type: optional "federated_identity_actor"`

          default: federated_identity_actor

        - `issuer: string`

        - `subject: string`

        - `audience: optional array of string`

        - `ip_address: optional string or null`

        - `user_agent: optional string or null`

      - `FederatedActor object`

        An external identity asserted by a trusted provider — a cloud-provider
        gateway or a customer-registered federation issuer — acting without an
        Anthropic-provisioned account or service account.

        - `type: optional "federated_actor"`

          default: federated_actor

        - `provider: Aws or Azure or Gcp or Oidc`

          - `Aws object`

            Asserting party: the AWS account the organization is bound to.

            - `type: optional "aws"`

              default: aws

            - `account_id: string`

            - `signed_principal: string`

              The AWS-signed ARN of the IAM principal that requested the token.

          - `Azure object`

            Asserting party: the Azure subscription the organization is bound to.

            - `type: optional "azure"`

              default: azure

            - `subscription_id: string`

          - `Gcp object`

            Asserting party: the GCP project the organization is bound to.

            - `type: optional "gcp"`

              default: gcp

            - `project_number: string`

          - `Oidc object`

            Asserting party: a customer-registered OIDC federation issuer.

            - `type: optional "oidc"`

              default: oidc

            - `issuer: optional string or null`

              The federation issuer's URL. Null when the presented credential failed verification.

        - `ip_address: optional string or null`

        - `subject: optional string or null`

          The provider's verified identifier for the caller; its form depends on the provider.

        - `user_agent: optional string or null`

      - `AttestedDeviceActor object`

        An attested mobile device authenticated via Apple App Attest.

        - `type: optional "attested_device_actor"`

          default: attested_device_actor

        - `external_client_id: string`

        - `kid_hash: string`

        - `ip_address: optional string or null`

        - `user_agent: optional string or null`

    - `cowork_session_id: string`

      Tagged ID of the updated session, e.g. "sess_01HX...".

    - `id: optional string`

      Unique identifier for the activity e.g. 'activity_abcd1234'

    - `claude_project_id: optional string or null`

      Tagged ID of the project the session was moved to, if any, e.g. "claude_proj_01HX...". Absent when the session was removed from its project.

    - `created_at: optional string`

      When this activity occurred.

      format: date-time

    - `organization_id: optional string or null`

      Organization ID this activity is associated with

    - `organization_uuid: optional string or null`

      Organization UUID where the activity occurred. Null when the activity is not tied to an organization (for example, login and logout events or calls to the Compliance API).

  - `DesignProjectArtifactPublished object`

    A Claude Design project's content was published as a claude.ai artifact, making a snapshot of one of its files viewable outside the project's sharing settings.

    - `type: optional "design_project_artifact_published"`

      default: design_project_artifact_published

    - `actor: APIActor or UserActor or UnauthenticatedUserActor or 9 more`

      - `APIActor object`

        - `type: optional "api_actor"`

          default: api_actor

        - `api_key_id: string`

        - `ip_address: string`

        - `user_agent: string`

      - `UserActor object`

        - `type: optional "user_actor"`

          default: user_actor

        - `email_address: string`

          format: email

        - `ip_address: string`

        - `user_agent: string`

        - `user_id: string`

      - `UnauthenticatedUserActor object`

        - `type: optional "unauthenticated_user_actor"`

          default: unauthenticated_user_actor

        - `ip_address: string`

        - `user_agent: string`

        - `unauthenticated_email_address: optional string or null`

          format: email

      - `AnthropicActor object`

        - `type: optional "anthropic_actor"`

          default: anthropic_actor

        - `email_address: optional string or null`

          format: email

      - `SystemActor object`

        Automated background processing performed by Anthropic systems, acting
        without a user or customer credential.

        - `type: optional "system_actor"`

          default: system_actor

        - `service: optional string or null`

          Name of the automated process that performed the action, when known.

      - `AgentActor object`

        An agent acting under its own identity rather than a user's.

        - `type: optional "agent_actor"`

          default: agent_actor

        - `agent_id: string`

          The agent's ID, such as "cagt_01HX...".

      - `AdminAPIKeyActor object`

        - `type: optional "admin_api_key_actor"`

          default: admin_api_key_actor

        - `admin_api_key_id: string`

        - `ip_address: string`

        - `user_agent: string`

      - `ServiceAccountActor object`

        - `type: optional "service_account_actor"`

          default: service_account_actor

        - `ip_address: string`

        - `service_account_id: string`

        - `user_agent: string`

      - `ScimDirectorySyncActor object`

        - `type: optional "scim_directory_sync_actor"`

          default: scim_directory_sync_actor

        - `directory_id: string`

        - `workos_event_id: string`

        - `idp_connection_type: optional string or null`

      - `FederatedIdentityActor object`

        A federated external workload authenticated via a verified OIDC token.

        Carries the verified issuer, subject, and audience claims from the
        presented JWT.

        - `type: optional "federated_identity_actor"`

          default: federated_identity_actor

        - `issuer: string`

        - `subject: string`

        - `audience: optional array of string`

        - `ip_address: optional string or null`

        - `user_agent: optional string or null`

      - `FederatedActor object`

        An external identity asserted by a trusted provider — a cloud-provider
        gateway or a customer-registered federation issuer — acting without an
        Anthropic-provisioned account or service account.

        - `type: optional "federated_actor"`

          default: federated_actor

        - `provider: Aws or Azure or Gcp or Oidc`

          - `Aws object`

            Asserting party: the AWS account the organization is bound to.

            - `type: optional "aws"`

              default: aws

            - `account_id: string`

            - `signed_principal: string`

              The AWS-signed ARN of the IAM principal that requested the token.

          - `Azure object`

            Asserting party: the Azure subscription the organization is bound to.

            - `type: optional "azure"`

              default: azure

            - `subscription_id: string`

          - `Gcp object`

            Asserting party: the GCP project the organization is bound to.

            - `type: optional "gcp"`

              default: gcp

            - `project_number: string`

          - `Oidc object`

            Asserting party: a customer-registered OIDC federation issuer.

            - `type: optional "oidc"`

              default: oidc

            - `issuer: optional string or null`

              The federation issuer's URL. Null when the presented credential failed verification.

        - `ip_address: optional string or null`

        - `subject: optional string or null`

          The provider's verified identifier for the caller; its form depends on the provider.

        - `user_agent: optional string or null`

      - `AttestedDeviceActor object`

        An attested mobile device authenticated via Apple App Attest.

        - `type: optional "attested_device_actor"`

          default: attested_device_actor

        - `external_client_id: string`

        - `kid_hash: string`

        - `ip_address: optional string or null`

        - `user_agent: optional string or null`

    - `design_project_id: string`

      The Design project whose content was published, e.g. "design_proj_01HX...".

    - `id: optional string`

      Unique identifier for the activity e.g. 'activity_abcd1234'

    - `created_at: optional string`

      When this activity occurred.

      format: date-time

    - `design_systems_migration_id: optional string or null`

      The migration run that published the artifact, e.g. "dsmg_01HX...". The actor is then the member who started the run, who need not be the project's owner. Omitted when no migration run published the artifact.

    - `is_public: optional boolean or null`

      True when the published artifact is publicly viewable after this call (anyone with the link). False when it is not — by default, a newly published artifact is visible only to the person who published it.

    - `organization_id: optional string or null`

      Organization ID this activity is associated with

    - `organization_uuid: optional string or null`

      Organization UUID where the activity occurred. Null when the activity is not tied to an organization (for example, login and logout events or calls to the Compliance API).

    - `project_type: optional string or null`

      The project's type: "project", "template", or "design_system".

  - `DesignProjectCreated object`

    A Claude Design project was created.

    - `type: optional "design_project_created"`

      default: design_project_created

    - `actor: APIActor or UserActor or UnauthenticatedUserActor or 9 more`

      - `APIActor object`

        - `type: optional "api_actor"`

          default: api_actor

        - `api_key_id: string`

        - `ip_address: string`

        - `user_agent: string`

      - `UserActor object`

        - `type: optional "user_actor"`

          default: user_actor

        - `email_address: string`

          format: email

        - `ip_address: string`

        - `user_agent: string`

        - `user_id: string`

      - `UnauthenticatedUserActor object`

        - `type: optional "unauthenticated_user_actor"`

          default: unauthenticated_user_actor

        - `ip_address: string`

        - `user_agent: string`

        - `unauthenticated_email_address: optional string or null`

          format: email

      - `AnthropicActor object`

        - `type: optional "anthropic_actor"`

          default: anthropic_actor

        - `email_address: optional string or null`

          format: email

      - `SystemActor object`

        Automated background processing performed by Anthropic systems, acting
        without a user or customer credential.

        - `type: optional "system_actor"`

          default: system_actor

        - `service: optional string or null`

          Name of the automated process that performed the action, when known.

      - `AgentActor object`

        An agent acting under its own identity rather than a user's.

        - `type: optional "agent_actor"`

          default: agent_actor

        - `agent_id: string`

          The agent's ID, such as "cagt_01HX...".

      - `AdminAPIKeyActor object`

        - `type: optional "admin_api_key_actor"`

          default: admin_api_key_actor

        - `admin_api_key_id: string`

        - `ip_address: string`

        - `user_agent: string`

      - `ServiceAccountActor object`

        - `type: optional "service_account_actor"`

          default: service_account_actor

        - `ip_address: string`

        - `service_account_id: string`

        - `user_agent: string`

      - `ScimDirectorySyncActor object`

        - `type: optional "scim_directory_sync_actor"`

          default: scim_directory_sync_actor

        - `directory_id: string`

        - `workos_event_id: string`

        - `idp_connection_type: optional string or null`

      - `FederatedIdentityActor object`

        A federated external workload authenticated via a verified OIDC token.

        Carries the verified issuer, subject, and audience claims from the
        presented JWT.

        - `type: optional "federated_identity_actor"`

          default: federated_identity_actor

        - `issuer: string`

        - `subject: string`

        - `audience: optional array of string`

        - `ip_address: optional string or null`

        - `user_agent: optional string or null`

      - `FederatedActor object`

        An external identity asserted by a trusted provider — a cloud-provider
        gateway or a customer-registered federation issuer — acting without an
        Anthropic-provisioned account or service account.

        - `type: optional "federated_actor"`

          default: federated_actor

        - `provider: Aws or Azure or Gcp or Oidc`

          - `Aws object`

            Asserting party: the AWS account the organization is bound to.

            - `type: optional "aws"`

              default: aws

            - `account_id: string`

            - `signed_principal: string`

              The AWS-signed ARN of the IAM principal that requested the token.

          - `Azure object`

            Asserting party: the Azure subscription the organization is bound to.

            - `type: optional "azure"`

              default: azure

            - `subscription_id: string`

          - `Gcp object`

            Asserting party: the GCP project the organization is bound to.

            - `type: optional "gcp"`

              default: gcp

            - `project_number: string`

          - `Oidc object`

            Asserting party: a customer-registered OIDC federation issuer.

            - `type: optional "oidc"`

              default: oidc

            - `issuer: optional string or null`

              The federation issuer's URL. Null when the presented credential failed verification.

        - `ip_address: optional string or null`

        - `subject: optional string or null`

          The provider's verified identifier for the caller; its form depends on the provider.

        - `user_agent: optional string or null`

      - `AttestedDeviceActor object`

        An attested mobile device authenticated via Apple App Attest.

        - `type: optional "attested_device_actor"`

          default: attested_device_actor

        - `external_client_id: string`

        - `kid_hash: string`

        - `ip_address: optional string or null`

        - `user_agent: optional string or null`

    - `creation_method: string`

      How the project was created: "direct", "duplicate", "remix", or "template_from_project".

    - `design_project_id: string`

      The Design project that was created, e.g. "design_proj_01HX...".

    - `id: optional string`

      Unique identifier for the activity e.g. 'activity_abcd1234'

    - `created_at: optional string`

      When this activity occurred.

      format: date-time

    - `organization_id: optional string or null`

      Organization ID this activity is associated with

    - `organization_uuid: optional string or null`

      Organization UUID where the activity occurred. Null when the activity is not tied to an organization (for example, login and logout events or calls to the Compliance API).

    - `project_type: optional string or null`

      The project type: "project", "template", or "design_system".

    - `source_project_id: optional string or null`

      The source project this was created from, when created via duplicate, remix, or template-from-project. Unset for direct creation.

  - `DesignProjectDeleted object`

    A Claude Design project was deleted.

    - `type: optional "design_project_deleted"`

      default: design_project_deleted

    - `actor: APIActor or UserActor or UnauthenticatedUserActor or 9 more`

      - `APIActor object`

        - `type: optional "api_actor"`

          default: api_actor

        - `api_key_id: string`

        - `ip_address: string`

        - `user_agent: string`

      - `UserActor object`

        - `type: optional "user_actor"`

          default: user_actor

        - `email_address: string`

          format: email

        - `ip_address: string`

        - `user_agent: string`

        - `user_id: string`

      - `UnauthenticatedUserActor object`

        - `type: optional "unauthenticated_user_actor"`

          default: unauthenticated_user_actor

        - `ip_address: string`

        - `user_agent: string`

        - `unauthenticated_email_address: optional string or null`

          format: email

      - `AnthropicActor object`

        - `type: optional "anthropic_actor"`

          default: anthropic_actor

        - `email_address: optional string or null`

          format: email

      - `SystemActor object`

        Automated background processing performed by Anthropic systems, acting
        without a user or customer credential.

        - `type: optional "system_actor"`

          default: system_actor

        - `service: optional string or null`

          Name of the automated process that performed the action, when known.

      - `AgentActor object`

        An agent acting under its own identity rather than a user's.

        - `type: optional "agent_actor"`

          default: agent_actor

        - `agent_id: string`

          The agent's ID, such as "cagt_01HX...".

      - `AdminAPIKeyActor object`

        - `type: optional "admin_api_key_actor"`

          default: admin_api_key_actor

        - `admin_api_key_id: string`

        - `ip_address: string`

        - `user_agent: string`

      - `ServiceAccountActor object`

        - `type: optional "service_account_actor"`

          default: service_account_actor

        - `ip_address: string`

        - `service_account_id: string`

        - `user_agent: string`

      - `ScimDirectorySyncActor object`

        - `type: optional "scim_directory_sync_actor"`

          default: scim_directory_sync_actor

        - `directory_id: string`

        - `workos_event_id: string`

        - `idp_connection_type: optional string or null`

      - `FederatedIdentityActor object`

        A federated external workload authenticated via a verified OIDC token.

        Carries the verified issuer, subject, and audience claims from the
        presented JWT.

        - `type: optional "federated_identity_actor"`

          default: federated_identity_actor

        - `issuer: string`

        - `subject: string`

        - `audience: optional array of string`

        - `ip_address: optional string or null`

        - `user_agent: optional string or null`

      - `FederatedActor object`

        An external identity asserted by a trusted provider — a cloud-provider
        gateway or a customer-registered federation issuer — acting without an
        Anthropic-provisioned account or service account.

        - `type: optional "federated_actor"`

          default: federated_actor

        - `provider: Aws or Azure or Gcp or Oidc`

          - `Aws object`

            Asserting party: the AWS account the organization is bound to.

            - `type: optional "aws"`

              default: aws

            - `account_id: string`

            - `signed_principal: string`

              The AWS-signed ARN of the IAM principal that requested the token.

          - `Azure object`

            Asserting party: the Azure subscription the organization is bound to.

            - `type: optional "azure"`

              default: azure

            - `subscription_id: string`

          - `Gcp object`

            Asserting party: the GCP project the organization is bound to.

            - `type: optional "gcp"`

              default: gcp

            - `project_number: string`

          - `Oidc object`

            Asserting party: a customer-registered OIDC federation issuer.

            - `type: optional "oidc"`

              default: oidc

            - `issuer: optional string or null`

              The federation issuer's URL. Null when the presented credential failed verification.

        - `ip_address: optional string or null`

        - `subject: optional string or null`

          The provider's verified identifier for the caller; its form depends on the provider.

        - `user_agent: optional string or null`

      - `AttestedDeviceActor object`

        An attested mobile device authenticated via Apple App Attest.

        - `type: optional "attested_device_actor"`

          default: attested_device_actor

        - `external_client_id: string`

        - `kid_hash: string`

        - `ip_address: optional string or null`

        - `user_agent: optional string or null`

    - `design_project_id: string`

      The Design project that was deleted, e.g. "design_proj_01HX...".

    - `id: optional string`

      Unique identifier for the activity e.g. 'activity_abcd1234'

    - `created_at: optional string`

      When this activity occurred.

      format: date-time

    - `organization_id: optional string or null`

      Organization ID this activity is associated with

    - `organization_uuid: optional string or null`

      Organization UUID where the activity occurred. Null when the activity is not tied to an organization (for example, login and logout events or calls to the Compliance API).

  - `DesignProjectMemberAdded object`

    A member was granted access to a Claude Design project.

    - `type: optional "design_project_member_added"`

      default: design_project_member_added

    - `actor: APIActor or UserActor or UnauthenticatedUserActor or 9 more`

      - `APIActor object`

        - `type: optional "api_actor"`

          default: api_actor

        - `api_key_id: string`

        - `ip_address: string`

        - `user_agent: string`

      - `UserActor object`

        - `type: optional "user_actor"`

          default: user_actor

        - `email_address: string`

          format: email

        - `ip_address: string`

        - `user_agent: string`

        - `user_id: string`

      - `UnauthenticatedUserActor object`

        - `type: optional "unauthenticated_user_actor"`

          default: unauthenticated_user_actor

        - `ip_address: string`

        - `user_agent: string`

        - `unauthenticated_email_address: optional string or null`

          format: email

      - `AnthropicActor object`

        - `type: optional "anthropic_actor"`

          default: anthropic_actor

        - `email_address: optional string or null`

          format: email

      - `SystemActor object`

        Automated background processing performed by Anthropic systems, acting
        without a user or customer credential.

        - `type: optional "system_actor"`

          default: system_actor

        - `service: optional string or null`

          Name of the automated process that performed the action, when known.

      - `AgentActor object`

        An agent acting under its own identity rather than a user's.

        - `type: optional "agent_actor"`

          default: agent_actor

        - `agent_id: string`

          The agent's ID, such as "cagt_01HX...".

      - `AdminAPIKeyActor object`

        - `type: optional "admin_api_key_actor"`

          default: admin_api_key_actor

        - `admin_api_key_id: string`

        - `ip_address: string`

        - `user_agent: string`

      - `ServiceAccountActor object`

        - `type: optional "service_account_actor"`

          default: service_account_actor

        - `ip_address: string`

        - `service_account_id: string`

        - `user_agent: string`

      - `ScimDirectorySyncActor object`

        - `type: optional "scim_directory_sync_actor"`

          default: scim_directory_sync_actor

        - `directory_id: string`

        - `workos_event_id: string`

        - `idp_connection_type: optional string or null`

      - `FederatedIdentityActor object`

        A federated external workload authenticated via a verified OIDC token.

        Carries the verified issuer, subject, and audience claims from the
        presented JWT.

        - `type: optional "federated_identity_actor"`

          default: federated_identity_actor

        - `issuer: string`

        - `subject: string`

        - `audience: optional array of string`

        - `ip_address: optional string or null`

        - `user_agent: optional string or null`

      - `FederatedActor object`

        An external identity asserted by a trusted provider — a cloud-provider
        gateway or a customer-registered federation issuer — acting without an
        Anthropic-provisioned account or service account.

        - `type: optional "federated_actor"`

          default: federated_actor

        - `provider: Aws or Azure or Gcp or Oidc`

          - `Aws object`

            Asserting party: the AWS account the organization is bound to.

            - `type: optional "aws"`

              default: aws

            - `account_id: string`

            - `signed_principal: string`

              The AWS-signed ARN of the IAM principal that requested the token.

          - `Azure object`

            Asserting party: the Azure subscription the organization is bound to.

            - `type: optional "azure"`

              default: azure

            - `subscription_id: string`

          - `Gcp object`

            Asserting party: the GCP project the organization is bound to.

            - `type: optional "gcp"`

              default: gcp

            - `project_number: string`

          - `Oidc object`

            Asserting party: a customer-registered OIDC federation issuer.

            - `type: optional "oidc"`

              default: oidc

            - `issuer: optional string or null`

              The federation issuer's URL. Null when the presented credential failed verification.

        - `ip_address: optional string or null`

        - `subject: optional string or null`

          The provider's verified identifier for the caller; its form depends on the provider.

        - `user_agent: optional string or null`

      - `AttestedDeviceActor object`

        An attested mobile device authenticated via Apple App Attest.

        - `type: optional "attested_device_actor"`

          default: attested_device_actor

        - `external_client_id: string`

        - `kid_hash: string`

        - `ip_address: optional string or null`

        - `user_agent: optional string or null`

    - `design_project_id: string`

      The Design project the member was added to, e.g. "design_proj_01HX...".

    - `principal_id: string`

      The member's identifier: a tagged user ID (e.g. "user_01HX...") for "account", the group's identifier for "compartment", or the service's identifier for "trusted_service".

    - `principal_type: string`

      The kind of member that was added: "account" (a user), "compartment" (a named access group), or "trusted_service" (an authorized agent).

    - `role: string`

      The role the member was granted: "viewer", "commenter", or "editor". Access-group ("compartment") members are always view-only.

    - `id: optional string`

      Unique identifier for the activity e.g. 'activity_abcd1234'

    - `created_at: optional string`

      When this activity occurred.

      format: date-time

    - `organization_id: optional string or null`

      Organization ID this activity is associated with

    - `organization_uuid: optional string or null`

      Organization UUID where the activity occurred. Null when the activity is not tied to an organization (for example, login and logout events or calls to the Compliance API).

    - `project_type: optional string or null`

      The project's type: "project", "template", or "design_system".

  - `DesignProjectMemberRemoved object`

    A member's access to a Claude Design project was revoked.

    - `type: optional "design_project_member_removed"`

      default: design_project_member_removed

    - `actor: APIActor or UserActor or UnauthenticatedUserActor or 9 more`

      - `APIActor object`

        - `type: optional "api_actor"`

          default: api_actor

        - `api_key_id: string`

        - `ip_address: string`

        - `user_agent: string`

      - `UserActor object`

        - `type: optional "user_actor"`

          default: user_actor

        - `email_address: string`

          format: email

        - `ip_address: string`

        - `user_agent: string`

        - `user_id: string`

      - `UnauthenticatedUserActor object`

        - `type: optional "unauthenticated_user_actor"`

          default: unauthenticated_user_actor

        - `ip_address: string`

        - `user_agent: string`

        - `unauthenticated_email_address: optional string or null`

          format: email

      - `AnthropicActor object`

        - `type: optional "anthropic_actor"`

          default: anthropic_actor

        - `email_address: optional string or null`

          format: email

      - `SystemActor object`

        Automated background processing performed by Anthropic systems, acting
        without a user or customer credential.

        - `type: optional "system_actor"`

          default: system_actor

        - `service: optional string or null`

          Name of the automated process that performed the action, when known.

      - `AgentActor object`

        An agent acting under its own identity rather than a user's.

        - `type: optional "agent_actor"`

          default: agent_actor

        - `agent_id: string`

          The agent's ID, such as "cagt_01HX...".

      - `AdminAPIKeyActor object`

        - `type: optional "admin_api_key_actor"`

          default: admin_api_key_actor

        - `admin_api_key_id: string`

        - `ip_address: string`

        - `user_agent: string`

      - `ServiceAccountActor object`

        - `type: optional "service_account_actor"`

          default: service_account_actor

        - `ip_address: string`

        - `service_account_id: string`

        - `user_agent: string`

      - `ScimDirectorySyncActor object`

        - `type: optional "scim_directory_sync_actor"`

          default: scim_directory_sync_actor

        - `directory_id: string`

        - `workos_event_id: string`

        - `idp_connection_type: optional string or null`

      - `FederatedIdentityActor object`

        A federated external workload authenticated via a verified OIDC token.

        Carries the verified issuer, subject, and audience claims from the
        presented JWT.

        - `type: optional "federated_identity_actor"`

          default: federated_identity_actor

        - `issuer: string`

        - `subject: string`

        - `audience: optional array of string`

        - `ip_address: optional string or null`

        - `user_agent: optional string or null`

      - `FederatedActor object`

        An external identity asserted by a trusted provider — a cloud-provider
        gateway or a customer-registered federation issuer — acting without an
        Anthropic-provisioned account or service account.

        - `type: optional "federated_actor"`

          default: federated_actor

        - `provider: Aws or Azure or Gcp or Oidc`

          - `Aws object`

            Asserting party: the AWS account the organization is bound to.

            - `type: optional "aws"`

              default: aws

            - `account_id: string`

            - `signed_principal: string`

              The AWS-signed ARN of the IAM principal that requested the token.

          - `Azure object`

            Asserting party: the Azure subscription the organization is bound to.

            - `type: optional "azure"`

              default: azure

            - `subscription_id: string`

          - `Gcp object`

            Asserting party: the GCP project the organization is bound to.

            - `type: optional "gcp"`

              default: gcp

            - `project_number: string`

          - `Oidc object`

            Asserting party: a customer-registered OIDC federation issuer.

            - `type: optional "oidc"`

              default: oidc

            - `issuer: optional string or null`

              The federation issuer's URL. Null when the presented credential failed verification.

        - `ip_address: optional string or null`

        - `subject: optional string or null`

          The provider's verified identifier for the caller; its form depends on the provider.

        - `user_agent: optional string or null`

      - `AttestedDeviceActor object`

        An attested mobile device authenticated via Apple App Attest.

        - `type: optional "attested_device_actor"`

          default: attested_device_actor

        - `external_client_id: string`

        - `kid_hash: string`

        - `ip_address: optional string or null`

        - `user_agent: optional string or null`

    - `design_project_id: string`

      The Design project the member was removed from, e.g. "design_proj_01HX...".

    - `principal_id: string`

      The member's identifier: a tagged user ID (e.g. "user_01HX...") for "account", the group's identifier for "compartment", or the service's identifier for "trusted_service".

    - `principal_type: string`

      The kind of member that was removed: "account" (a user), "compartment" (a named access group), or "trusted_service" (an authorized agent).

    - `id: optional string`

      Unique identifier for the activity e.g. 'activity_abcd1234'

    - `created_at: optional string`

      When this activity occurred.

      format: date-time

    - `organization_id: optional string or null`

      Organization ID this activity is associated with

    - `organization_uuid: optional string or null`

      Organization UUID where the activity occurred. Null when the activity is not tied to an organization (for example, login and logout events or calls to the Compliance API).

    - `project_type: optional string or null`

      The project's type: "project", "template", or "design_system".

  - `DesignProjectMemberRoleUpdated object`

    A Claude Design project member's role was changed.

    - `type: optional "design_project_member_role_updated"`

      default: design_project_member_role_updated

    - `actor: APIActor or UserActor or UnauthenticatedUserActor or 9 more`

      - `APIActor object`

        - `type: optional "api_actor"`

          default: api_actor

        - `api_key_id: string`

        - `ip_address: string`

        - `user_agent: string`

      - `UserActor object`

        - `type: optional "user_actor"`

          default: user_actor

        - `email_address: string`

          format: email

        - `ip_address: string`

        - `user_agent: string`

        - `user_id: string`

      - `UnauthenticatedUserActor object`

        - `type: optional "unauthenticated_user_actor"`

          default: unauthenticated_user_actor

        - `ip_address: string`

        - `user_agent: string`

        - `unauthenticated_email_address: optional string or null`

          format: email

      - `AnthropicActor object`

        - `type: optional "anthropic_actor"`

          default: anthropic_actor

        - `email_address: optional string or null`

          format: email

      - `SystemActor object`

        Automated background processing performed by Anthropic systems, acting
        without a user or customer credential.

        - `type: optional "system_actor"`

          default: system_actor

        - `service: optional string or null`

          Name of the automated process that performed the action, when known.

      - `AgentActor object`

        An agent acting under its own identity rather than a user's.

        - `type: optional "agent_actor"`

          default: agent_actor

        - `agent_id: string`

          The agent's ID, such as "cagt_01HX...".

      - `AdminAPIKeyActor object`

        - `type: optional "admin_api_key_actor"`

          default: admin_api_key_actor

        - `admin_api_key_id: string`

        - `ip_address: string`

        - `user_agent: string`

      - `ServiceAccountActor object`

        - `type: optional "service_account_actor"`

          default: service_account_actor

        - `ip_address: string`

        - `service_account_id: string`

        - `user_agent: string`

      - `ScimDirectorySyncActor object`

        - `type: optional "scim_directory_sync_actor"`

          default: scim_directory_sync_actor

        - `directory_id: string`

        - `workos_event_id: string`

        - `idp_connection_type: optional string or null`

      - `FederatedIdentityActor object`

        A federated external workload authenticated via a verified OIDC token.

        Carries the verified issuer, subject, and audience claims from the
        presented JWT.

        - `type: optional "federated_identity_actor"`

          default: federated_identity_actor

        - `issuer: string`

        - `subject: string`

        - `audience: optional array of string`

        - `ip_address: optional string or null`

        - `user_agent: optional string or null`

      - `FederatedActor object`

        An external identity asserted by a trusted provider — a cloud-provider
        gateway or a customer-registered federation issuer — acting without an
        Anthropic-provisioned account or service account.

        - `type: optional "federated_actor"`

          default: federated_actor

        - `provider: Aws or Azure or Gcp or Oidc`

          - `Aws object`

            Asserting party: the AWS account the organization is bound to.

            - `type: optional "aws"`

              default: aws

            - `account_id: string`

            - `signed_principal: string`

              The AWS-signed ARN of the IAM principal that requested the token.

          - `Azure object`

            Asserting party: the Azure subscription the organization is bound to.

            - `type: optional "azure"`

              default: azure

            - `subscription_id: string`

          - `Gcp object`

            Asserting party: the GCP project the organization is bound to.

            - `type: optional "gcp"`

              default: gcp

            - `project_number: string`

          - `Oidc object`

            Asserting party: a customer-registered OIDC federation issuer.

            - `type: optional "oidc"`

              default: oidc

            - `issuer: optional string or null`

              The federation issuer's URL. Null when the presented credential failed verification.

        - `ip_address: optional string or null`

        - `subject: optional string or null`

          The provider's verified identifier for the caller; its form depends on the provider.

        - `user_agent: optional string or null`

      - `AttestedDeviceActor object`

        An attested mobile device authenticated via Apple App Attest.

        - `type: optional "attested_device_actor"`

          default: attested_device_actor

        - `external_client_id: string`

        - `kid_hash: string`

        - `ip_address: optional string or null`

        - `user_agent: optional string or null`

    - `design_project_id: string`

      The Design project the member belongs to, e.g. "design_proj_01HX...".

    - `principal_id: string`

      The member's identifier: a tagged user ID (e.g. "user_01HX...") for "account", the group's identifier for "compartment", or the service's identifier for "trusted_service".

    - `principal_type: string`

      The kind of member whose role was changed: "account" (a user), "compartment" (a named access group), or "trusted_service" (an authorized agent).

    - `role: string`

      The member's role after the change: "viewer", "commenter", or "editor".

    - `id: optional string`

      Unique identifier for the activity e.g. 'activity_abcd1234'

    - `created_at: optional string`

      When this activity occurred.

      format: date-time

    - `organization_id: optional string or null`

      Organization ID this activity is associated with

    - `organization_uuid: optional string or null`

      Organization UUID where the activity occurred. Null when the activity is not tied to an organization (for example, login and logout events or calls to the Compliance API).

    - `previous_role: optional string or null`

      The member's role before the change.

    - `project_type: optional string or null`

      The project's type: "project", "template", or "design_system".

  - `DesignProjectPublished object`

    A Claude Design template or design system was published, making it discoverable by everyone in its organization.

    - `type: optional "design_project_published"`

      default: design_project_published

    - `actor: APIActor or UserActor or UnauthenticatedUserActor or 9 more`

      - `APIActor object`

        - `type: optional "api_actor"`

          default: api_actor

        - `api_key_id: string`

        - `ip_address: string`

        - `user_agent: string`

      - `UserActor object`

        - `type: optional "user_actor"`

          default: user_actor

        - `email_address: string`

          format: email

        - `ip_address: string`

        - `user_agent: string`

        - `user_id: string`

      - `UnauthenticatedUserActor object`

        - `type: optional "unauthenticated_user_actor"`

          default: unauthenticated_user_actor

        - `ip_address: string`

        - `user_agent: string`

        - `unauthenticated_email_address: optional string or null`

          format: email

      - `AnthropicActor object`

        - `type: optional "anthropic_actor"`

          default: anthropic_actor

        - `email_address: optional string or null`

          format: email

      - `SystemActor object`

        Automated background processing performed by Anthropic systems, acting
        without a user or customer credential.

        - `type: optional "system_actor"`

          default: system_actor

        - `service: optional string or null`

          Name of the automated process that performed the action, when known.

      - `AgentActor object`

        An agent acting under its own identity rather than a user's.

        - `type: optional "agent_actor"`

          default: agent_actor

        - `agent_id: string`

          The agent's ID, such as "cagt_01HX...".

      - `AdminAPIKeyActor object`

        - `type: optional "admin_api_key_actor"`

          default: admin_api_key_actor

        - `admin_api_key_id: string`

        - `ip_address: string`

        - `user_agent: string`

      - `ServiceAccountActor object`

        - `type: optional "service_account_actor"`

          default: service_account_actor

        - `ip_address: string`

        - `service_account_id: string`

        - `user_agent: string`

      - `ScimDirectorySyncActor object`

        - `type: optional "scim_directory_sync_actor"`

          default: scim_directory_sync_actor

        - `directory_id: string`

        - `workos_event_id: string`

        - `idp_connection_type: optional string or null`

      - `FederatedIdentityActor object`

        A federated external workload authenticated via a verified OIDC token.

        Carries the verified issuer, subject, and audience claims from the
        presented JWT.

        - `type: optional "federated_identity_actor"`

          default: federated_identity_actor

        - `issuer: string`

        - `subject: string`

        - `audience: optional array of string`

        - `ip_address: optional string or null`

        - `user_agent: optional string or null`

      - `FederatedActor object`

        An external identity asserted by a trusted provider — a cloud-provider
        gateway or a customer-registered federation issuer — acting without an
        Anthropic-provisioned account or service account.

        - `type: optional "federated_actor"`

          default: federated_actor

        - `provider: Aws or Azure or Gcp or Oidc`

          - `Aws object`

            Asserting party: the AWS account the organization is bound to.

            - `type: optional "aws"`

              default: aws

            - `account_id: string`

            - `signed_principal: string`

              The AWS-signed ARN of the IAM principal that requested the token.

          - `Azure object`

            Asserting party: the Azure subscription the organization is bound to.

            - `type: optional "azure"`

              default: azure

            - `subscription_id: string`

          - `Gcp object`

            Asserting party: the GCP project the organization is bound to.

            - `type: optional "gcp"`

              default: gcp

            - `project_number: string`

          - `Oidc object`

            Asserting party: a customer-registered OIDC federation issuer.

            - `type: optional "oidc"`

              default: oidc

            - `issuer: optional string or null`

              The federation issuer's URL. Null when the presented credential failed verification.

        - `ip_address: optional string or null`

        - `subject: optional string or null`

          The provider's verified identifier for the caller; its form depends on the provider.

        - `user_agent: optional string or null`

      - `AttestedDeviceActor object`

        An attested mobile device authenticated via Apple App Attest.

        - `type: optional "attested_device_actor"`

          default: attested_device_actor

        - `external_client_id: string`

        - `kid_hash: string`

        - `ip_address: optional string or null`

        - `user_agent: optional string or null`

    - `design_project_id: string`

      The Design project that was published, e.g. "design_proj_01HX...".

    - `id: optional string`

      Unique identifier for the activity e.g. 'activity_abcd1234'

    - `created_at: optional string`

      When this activity occurred.

      format: date-time

    - `organization_id: optional string or null`

      Organization ID this activity is associated with

    - `organization_uuid: optional string or null`

      Organization UUID where the activity occurred. Null when the activity is not tied to an organization (for example, login and logout events or calls to the Compliance API).

    - `project_type: optional string or null`

      The project's type: "template" or "design_system".

  - `DesignProjectSharingUpdated object`

    A Claude Design project's link-sharing settings were changed — who the project's link works for, and what people opening it through the link may do. Access granted to individual members is reported separately (see design_project_member_added).

    - `type: optional "design_project_sharing_updated"`

      default: design_project_sharing_updated

    - `actor: APIActor or UserActor or UnauthenticatedUserActor or 9 more`

      - `APIActor object`

        - `type: optional "api_actor"`

          default: api_actor

        - `api_key_id: string`

        - `ip_address: string`

        - `user_agent: string`

      - `UserActor object`

        - `type: optional "user_actor"`

          default: user_actor

        - `email_address: string`

          format: email

        - `ip_address: string`

        - `user_agent: string`

        - `user_id: string`

      - `UnauthenticatedUserActor object`

        - `type: optional "unauthenticated_user_actor"`

          default: unauthenticated_user_actor

        - `ip_address: string`

        - `user_agent: string`

        - `unauthenticated_email_address: optional string or null`

          format: email

      - `AnthropicActor object`

        - `type: optional "anthropic_actor"`

          default: anthropic_actor

        - `email_address: optional string or null`

          format: email

      - `SystemActor object`

        Automated background processing performed by Anthropic systems, acting
        without a user or customer credential.

        - `type: optional "system_actor"`

          default: system_actor

        - `service: optional string or null`

          Name of the automated process that performed the action, when known.

      - `AgentActor object`

        An agent acting under its own identity rather than a user's.

        - `type: optional "agent_actor"`

          default: agent_actor

        - `agent_id: string`

          The agent's ID, such as "cagt_01HX...".

      - `AdminAPIKeyActor object`

        - `type: optional "admin_api_key_actor"`

          default: admin_api_key_actor

        - `admin_api_key_id: string`

        - `ip_address: string`

        - `user_agent: string`

      - `ServiceAccountActor object`

        - `type: optional "service_account_actor"`

          default: service_account_actor

        - `ip_address: string`

        - `service_account_id: string`

        - `user_agent: string`

      - `ScimDirectorySyncActor object`

        - `type: optional "scim_directory_sync_actor"`

          default: scim_directory_sync_actor

        - `directory_id: string`

        - `workos_event_id: string`

        - `idp_connection_type: optional string or null`

      - `FederatedIdentityActor object`

        A federated external workload authenticated via a verified OIDC token.

        Carries the verified issuer, subject, and audience claims from the
        presented JWT.

        - `type: optional "federated_identity_actor"`

          default: federated_identity_actor

        - `issuer: string`

        - `subject: string`

        - `audience: optional array of string`

        - `ip_address: optional string or null`

        - `user_agent: optional string or null`

      - `FederatedActor object`

        An external identity asserted by a trusted provider — a cloud-provider
        gateway or a customer-registered federation issuer — acting without an
        Anthropic-provisioned account or service account.

        - `type: optional "federated_actor"`

          default: federated_actor

        - `provider: Aws or Azure or Gcp or Oidc`

          - `Aws object`

            Asserting party: the AWS account the organization is bound to.

            - `type: optional "aws"`

              default: aws

            - `account_id: string`

            - `signed_principal: string`

              The AWS-signed ARN of the IAM principal that requested the token.

          - `Azure object`

            Asserting party: the Azure subscription the organization is bound to.

            - `type: optional "azure"`

              default: azure

            - `subscription_id: string`

          - `Gcp object`

            Asserting party: the GCP project the organization is bound to.

            - `type: optional "gcp"`

              default: gcp

            - `project_number: string`

          - `Oidc object`

            Asserting party: a customer-registered OIDC federation issuer.

            - `type: optional "oidc"`

              default: oidc

            - `issuer: optional string or null`

              The federation issuer's URL. Null when the presented credential failed verification.

        - `ip_address: optional string or null`

        - `subject: optional string or null`

          The provider's verified identifier for the caller; its form depends on the provider.

        - `user_agent: optional string or null`

      - `AttestedDeviceActor object`

        An attested mobile device authenticated via Apple App Attest.

        - `type: optional "attested_device_actor"`

          default: attested_device_actor

        - `external_client_id: string`

        - `kid_hash: string`

        - `ip_address: optional string or null`

        - `user_agent: optional string or null`

    - `design_project_id: string`

      The Design project whose sharing settings changed, e.g. "design_proj_01HX...".

    - `new_link_permission: string`

      What people opening the project through its link may do after the change: "view", "comment", or "edit".

    - `new_scope: string`

      Who the project link is set to work for after the change: "invited" (only the owner and individually invited members) or "org" (anyone in the project's organization, where the organization's own sharing settings allow org-wide visibility). This records the project's stored setting as changed by the actor; organization-level settings can further restrict who the link actually admits, and changes to those settings are not project events. Projects created before link sharing was restricted may also report a legacy "public" value.

    - `id: optional string`

      Unique identifier for the activity e.g. 'activity_abcd1234'

    - `created_at: optional string`

      When this activity occurred.

      format: date-time

    - `organization_id: optional string or null`

      Organization ID this activity is associated with

    - `organization_uuid: optional string or null`

      Organization UUID where the activity occurred. Null when the activity is not tied to an organization (for example, login and logout events or calls to the Compliance API).

    - `previous_link_permission: optional string or null`

      What people opening the project through its link could do before the change.

    - `previous_scope: optional string or null`

      Who the project link was set to work for before the change — the stored setting, with the same organization-level caveat as new_scope. May include the legacy "public" value.

    - `project_type: optional string or null`

      The project's type: "project", "template", or "design_system".

  - `DesignProjectStatementAccepted object`

    A member at a HIPAA organization chose to move Claude Design projects to claude.ai artifacts after being shown a statement about the move.

    - `type: optional "design_project_statement_accepted"`

      default: design_project_statement_accepted

    - `action: "move" or "unspecified"`

      What the member chose to do.

      - `"move"`

      - `"unspecified"`

    - `actor: APIActor or UserActor or UnauthenticatedUserActor or 9 more`

      - `APIActor object`

        - `type: optional "api_actor"`

          default: api_actor

        - `api_key_id: string`

        - `ip_address: string`

        - `user_agent: string`

      - `UserActor object`

        - `type: optional "user_actor"`

          default: user_actor

        - `email_address: string`

          format: email

        - `ip_address: string`

        - `user_agent: string`

        - `user_id: string`

      - `UnauthenticatedUserActor object`

        - `type: optional "unauthenticated_user_actor"`

          default: unauthenticated_user_actor

        - `ip_address: string`

        - `user_agent: string`

        - `unauthenticated_email_address: optional string or null`

          format: email

      - `AnthropicActor object`

        - `type: optional "anthropic_actor"`

          default: anthropic_actor

        - `email_address: optional string or null`

          format: email

      - `SystemActor object`

        Automated background processing performed by Anthropic systems, acting
        without a user or customer credential.

        - `type: optional "system_actor"`

          default: system_actor

        - `service: optional string or null`

          Name of the automated process that performed the action, when known.

      - `AgentActor object`

        An agent acting under its own identity rather than a user's.

        - `type: optional "agent_actor"`

          default: agent_actor

        - `agent_id: string`

          The agent's ID, such as "cagt_01HX...".

      - `AdminAPIKeyActor object`

        - `type: optional "admin_api_key_actor"`

          default: admin_api_key_actor

        - `admin_api_key_id: string`

        - `ip_address: string`

        - `user_agent: string`

      - `ServiceAccountActor object`

        - `type: optional "service_account_actor"`

          default: service_account_actor

        - `ip_address: string`

        - `service_account_id: string`

        - `user_agent: string`

      - `ScimDirectorySyncActor object`

        - `type: optional "scim_directory_sync_actor"`

          default: scim_directory_sync_actor

        - `directory_id: string`

        - `workos_event_id: string`

        - `idp_connection_type: optional string or null`

      - `FederatedIdentityActor object`

        A federated external workload authenticated via a verified OIDC token.

        Carries the verified issuer, subject, and audience claims from the
        presented JWT.

        - `type: optional "federated_identity_actor"`

          default: federated_identity_actor

        - `issuer: string`

        - `subject: string`

        - `audience: optional array of string`

        - `ip_address: optional string or null`

        - `user_agent: optional string or null`

      - `FederatedActor object`

        An external identity asserted by a trusted provider — a cloud-provider
        gateway or a customer-registered federation issuer — acting without an
        Anthropic-provisioned account or service account.

        - `type: optional "federated_actor"`

          default: federated_actor

        - `provider: Aws or Azure or Gcp or Oidc`

          - `Aws object`

            Asserting party: the AWS account the organization is bound to.

            - `type: optional "aws"`

              default: aws

            - `account_id: string`

            - `signed_principal: string`

              The AWS-signed ARN of the IAM principal that requested the token.

          - `Azure object`

            Asserting party: the Azure subscription the organization is bound to.

            - `type: optional "azure"`

              default: azure

            - `subscription_id: string`

          - `Gcp object`

            Asserting party: the GCP project the organization is bound to.

            - `type: optional "gcp"`

              default: gcp

            - `project_number: string`

          - `Oidc object`

            Asserting party: a customer-registered OIDC federation issuer.

            - `type: optional "oidc"`

              default: oidc

            - `issuer: optional string or null`

              The federation issuer's URL. Null when the presented credential failed verification.

        - `ip_address: optional string or null`

        - `subject: optional string or null`

          The provider's verified identifier for the caller; its form depends on the provider.

        - `user_agent: optional string or null`

      - `AttestedDeviceActor object`

        An attested mobile device authenticated via Apple App Attest.

        - `type: optional "attested_device_actor"`

          default: attested_device_actor

        - `external_client_id: string`

        - `kid_hash: string`

        - `ip_address: optional string or null`

        - `user_agent: optional string or null`

    - `statement_id: string`

      Which statement it was, e.g. "one-2026-11". New wording gets a new value.

    - `id: optional string`

      Unique identifier for the activity e.g. 'activity_abcd1234'

    - `created_at: optional string`

      When this activity occurred.

      format: date-time

    - `design_project_id: optional string or null`

      The project, where the member moved one project, e.g. "design_proj_01HX...". Absent otherwise.

    - `design_systems_migration_id: optional string or null`

      The migration the member started or joined, as named by its design_systems_migration_started activity, e.g. "dsmg_01HX...". A migration that never began has no such activity. Absent otherwise.

    - `organization_id: optional string or null`

      Organization ID this activity is associated with

    - `organization_uuid: optional string or null`

      Organization UUID where the activity occurred. Null when the activity is not tied to an organization (for example, login and logout events or calls to the Compliance API).

    - `project_count: optional number or null`

      How many projects were on the migration's list when the member made that choice. Their page may have shown more. Absent where there was no list.

  - `DesignProjectUnpublished object`

    A Claude Design template or design system was unpublished, removing it from its organization's shared gallery.

    - `type: optional "design_project_unpublished"`

      default: design_project_unpublished

    - `actor: APIActor or UserActor or UnauthenticatedUserActor or 9 more`

      - `APIActor object`

        - `type: optional "api_actor"`

          default: api_actor

        - `api_key_id: string`

        - `ip_address: string`

        - `user_agent: string`

      - `UserActor object`

        - `type: optional "user_actor"`

          default: user_actor

        - `email_address: string`

          format: email

        - `ip_address: string`

        - `user_agent: string`

        - `user_id: string`

      - `UnauthenticatedUserActor object`

        - `type: optional "unauthenticated_user_actor"`

          default: unauthenticated_user_actor

        - `ip_address: string`

        - `user_agent: string`

        - `unauthenticated_email_address: optional string or null`

          format: email

      - `AnthropicActor object`

        - `type: optional "anthropic_actor"`

          default: anthropic_actor

        - `email_address: optional string or null`

          format: email

      - `SystemActor object`

        Automated background processing performed by Anthropic systems, acting
        without a user or customer credential.

        - `type: optional "system_actor"`

          default: system_actor

        - `service: optional string or null`

          Name of the automated process that performed the action, when known.

      - `AgentActor object`

        An agent acting under its own identity rather than a user's.

        - `type: optional "agent_actor"`

          default: agent_actor

        - `agent_id: string`

          The agent's ID, such as "cagt_01HX...".

      - `AdminAPIKeyActor object`

        - `type: optional "admin_api_key_actor"`

          default: admin_api_key_actor

        - `admin_api_key_id: string`

        - `ip_address: string`

        - `user_agent: string`

      - `ServiceAccountActor object`

        - `type: optional "service_account_actor"`

          default: service_account_actor

        - `ip_address: string`

        - `service_account_id: string`

        - `user_agent: string`

      - `ScimDirectorySyncActor object`

        - `type: optional "scim_directory_sync_actor"`

          default: scim_directory_sync_actor

        - `directory_id: string`

        - `workos_event_id: string`

        - `idp_connection_type: optional string or null`

      - `FederatedIdentityActor object`

        A federated external workload authenticated via a verified OIDC token.

        Carries the verified issuer, subject, and audience claims from the
        presented JWT.

        - `type: optional "federated_identity_actor"`

          default: federated_identity_actor

        - `issuer: string`

        - `subject: string`

        - `audience: optional array of string`

        - `ip_address: optional string or null`

        - `user_agent: optional string or null`

      - `FederatedActor object`

        An external identity asserted by a trusted provider — a cloud-provider
        gateway or a customer-registered federation issuer — acting without an
        Anthropic-provisioned account or service account.

        - `type: optional "federated_actor"`

          default: federated_actor

        - `provider: Aws or Azure or Gcp or Oidc`

          - `Aws object`

            Asserting party: the AWS account the organization is bound to.

            - `type: optional "aws"`

              default: aws

            - `account_id: string`

            - `signed_principal: string`

              The AWS-signed ARN of the IAM principal that requested the token.

          - `Azure object`

            Asserting party: the Azure subscription the organization is bound to.

            - `type: optional "azure"`

              default: azure

            - `subscription_id: string`

          - `Gcp object`

            Asserting party: the GCP project the organization is bound to.

            - `type: optional "gcp"`

              default: gcp

            - `project_number: string`

          - `Oidc object`

            Asserting party: a customer-registered OIDC federation issuer.

            - `type: optional "oidc"`

              default: oidc

            - `issuer: optional string or null`

              The federation issuer's URL. Null when the presented credential failed verification.

        - `ip_address: optional string or null`

        - `subject: optional string or null`

          The provider's verified identifier for the caller; its form depends on the provider.

        - `user_agent: optional string or null`

      - `AttestedDeviceActor object`

        An attested mobile device authenticated via Apple App Attest.

        - `type: optional "attested_device_actor"`

          default: attested_device_actor

        - `external_client_id: string`

        - `kid_hash: string`

        - `ip_address: optional string or null`

        - `user_agent: optional string or null`

    - `design_project_id: string`

      The Design project that was unpublished, e.g. "design_proj_01HX...".

    - `id: optional string`

      Unique identifier for the activity e.g. 'activity_abcd1234'

    - `created_at: optional string`

      When this activity occurred.

      format: date-time

    - `organization_id: optional string or null`

      Organization ID this activity is associated with

    - `organization_uuid: optional string or null`

      Organization UUID where the activity occurred. Null when the activity is not tied to an organization (for example, login and logout events or calls to the Compliance API).

    - `project_type: optional string or null`

      The project's type: "template" or "design_system".

  - `DesignProjectUpdated object`

    A Claude Design project's metadata was updated.

    - `type: optional "design_project_updated"`

      default: design_project_updated

    - `actor: APIActor or UserActor or UnauthenticatedUserActor or 9 more`

      - `APIActor object`

        - `type: optional "api_actor"`

          default: api_actor

        - `api_key_id: string`

        - `ip_address: string`

        - `user_agent: string`

      - `UserActor object`

        - `type: optional "user_actor"`

          default: user_actor

        - `email_address: string`

          format: email

        - `ip_address: string`

        - `user_agent: string`

        - `user_id: string`

      - `UnauthenticatedUserActor object`

        - `type: optional "unauthenticated_user_actor"`

          default: unauthenticated_user_actor

        - `ip_address: string`

        - `user_agent: string`

        - `unauthenticated_email_address: optional string or null`

          format: email

      - `AnthropicActor object`

        - `type: optional "anthropic_actor"`

          default: anthropic_actor

        - `email_address: optional string or null`

          format: email

      - `SystemActor object`

        Automated background processing performed by Anthropic systems, acting
        without a user or customer credential.

        - `type: optional "system_actor"`

          default: system_actor

        - `service: optional string or null`

          Name of the automated process that performed the action, when known.

      - `AgentActor object`

        An agent acting under its own identity rather than a user's.

        - `type: optional "agent_actor"`

          default: agent_actor

        - `agent_id: string`

          The agent's ID, such as "cagt_01HX...".

      - `AdminAPIKeyActor object`

        - `type: optional "admin_api_key_actor"`

          default: admin_api_key_actor

        - `admin_api_key_id: string`

        - `ip_address: string`

        - `user_agent: string`

      - `ServiceAccountActor object`

        - `type: optional "service_account_actor"`

          default: service_account_actor

        - `ip_address: string`

        - `service_account_id: string`

        - `user_agent: string`

      - `ScimDirectorySyncActor object`

        - `type: optional "scim_directory_sync_actor"`

          default: scim_directory_sync_actor

        - `directory_id: string`

        - `workos_event_id: string`

        - `idp_connection_type: optional string or null`

      - `FederatedIdentityActor object`

        A federated external workload authenticated via a verified OIDC token.

        Carries the verified issuer, subject, and audience claims from the
        presented JWT.

        - `type: optional "federated_identity_actor"`

          default: federated_identity_actor

        - `issuer: string`

        - `subject: string`

        - `audience: optional array of string`

        - `ip_address: optional string or null`

        - `user_agent: optional string or null`

      - `FederatedActor object`

        An external identity asserted by a trusted provider — a cloud-provider
        gateway or a customer-registered federation issuer — acting without an
        Anthropic-provisioned account or service account.

        - `type: optional "federated_actor"`

          default: federated_actor

        - `provider: Aws or Azure or Gcp or Oidc`

          - `Aws object`

            Asserting party: the AWS account the organization is bound to.

            - `type: optional "aws"`

              default: aws

            - `account_id: string`

            - `signed_principal: string`

              The AWS-signed ARN of the IAM principal that requested the token.

          - `Azure object`

            Asserting party: the Azure subscription the organization is bound to.

            - `type: optional "azure"`

              default: azure

            - `subscription_id: string`

          - `Gcp object`

            Asserting party: the GCP project the organization is bound to.

            - `type: optional "gcp"`

              default: gcp

            - `project_number: string`

          - `Oidc object`

            Asserting party: a customer-registered OIDC federation issuer.

            - `type: optional "oidc"`

              default: oidc

            - `issuer: optional string or null`

              The federation issuer's URL. Null when the presented credential failed verification.

        - `ip_address: optional string or null`

        - `subject: optional string or null`

          The provider's verified identifier for the caller; its form depends on the provider.

        - `user_agent: optional string or null`

      - `AttestedDeviceActor object`

        An attested mobile device authenticated via Apple App Attest.

        - `type: optional "attested_device_actor"`

          default: attested_device_actor

        - `external_client_id: string`

        - `kid_hash: string`

        - `ip_address: optional string or null`

        - `user_agent: optional string or null`

    - `design_project_id: string`

      The Design project that was updated, e.g. "design_proj_01HX...".

    - `id: optional string`

      Unique identifier for the activity e.g. 'activity_abcd1234'

    - `created_at: optional string`

      When this activity occurred.

      format: date-time

    - `organization_id: optional string or null`

      Organization ID this activity is associated with

    - `organization_uuid: optional string or null`

      Organization UUID where the activity occurred. Null when the activity is not tied to an organization (for example, login and logout events or calls to the Compliance API).

    - `project_type: optional string or null`

      The project's type after the update: "project", "template", or "design_system". Present only when the update changed it.

    - `updated_fields: optional array of string`

      Names of the fields changed by this update, e.g. "name", "description", "project_type", "design_systems".

  - `DesignProjectVersionRestored object`

    A Claude Design project's working tree was rolled back to a previously saved version, replacing its current files with that version's files.

    - `type: optional "design_project_version_restored"`

      default: design_project_version_restored

    - `actor: APIActor or UserActor or UnauthenticatedUserActor or 9 more`

      - `APIActor object`

        - `type: optional "api_actor"`

          default: api_actor

        - `api_key_id: string`

        - `ip_address: string`

        - `user_agent: string`

      - `UserActor object`

        - `type: optional "user_actor"`

          default: user_actor

        - `email_address: string`

          format: email

        - `ip_address: string`

        - `user_agent: string`

        - `user_id: string`

      - `UnauthenticatedUserActor object`

        - `type: optional "unauthenticated_user_actor"`

          default: unauthenticated_user_actor

        - `ip_address: string`

        - `user_agent: string`

        - `unauthenticated_email_address: optional string or null`

          format: email

      - `AnthropicActor object`

        - `type: optional "anthropic_actor"`

          default: anthropic_actor

        - `email_address: optional string or null`

          format: email

      - `SystemActor object`

        Automated background processing performed by Anthropic systems, acting
        without a user or customer credential.

        - `type: optional "system_actor"`

          default: system_actor

        - `service: optional string or null`

          Name of the automated process that performed the action, when known.

      - `AgentActor object`

        An agent acting under its own identity rather than a user's.

        - `type: optional "agent_actor"`

          default: agent_actor

        - `agent_id: string`

          The agent's ID, such as "cagt_01HX...".

      - `AdminAPIKeyActor object`

        - `type: optional "admin_api_key_actor"`

          default: admin_api_key_actor

        - `admin_api_key_id: string`

        - `ip_address: string`

        - `user_agent: string`

      - `ServiceAccountActor object`

        - `type: optional "service_account_actor"`

          default: service_account_actor

        - `ip_address: string`

        - `service_account_id: string`

        - `user_agent: string`

      - `ScimDirectorySyncActor object`

        - `type: optional "scim_directory_sync_actor"`

          default: scim_directory_sync_actor

        - `directory_id: string`

        - `workos_event_id: string`

        - `idp_connection_type: optional string or null`

      - `FederatedIdentityActor object`

        A federated external workload authenticated via a verified OIDC token.

        Carries the verified issuer, subject, and audience claims from the
        presented JWT.

        - `type: optional "federated_identity_actor"`

          default: federated_identity_actor

        - `issuer: string`

        - `subject: string`

        - `audience: optional array of string`

        - `ip_address: optional string or null`

        - `user_agent: optional string or null`

      - `FederatedActor object`

        An external identity asserted by a trusted provider — a cloud-provider
        gateway or a customer-registered federation issuer — acting without an
        Anthropic-provisioned account or service account.

        - `type: optional "federated_actor"`

          default: federated_actor

        - `provider: Aws or Azure or Gcp or Oidc`

          - `Aws object`

            Asserting party: the AWS account the organization is bound to.

            - `type: optional "aws"`

              default: aws

            - `account_id: string`

            - `signed_principal: string`

              The AWS-signed ARN of the IAM principal that requested the token.

          - `Azure object`

            Asserting party: the Azure subscription the organization is bound to.

            - `type: optional "azure"`

              default: azure

            - `subscription_id: string`

          - `Gcp object`

            Asserting party: the GCP project the organization is bound to.

            - `type: optional "gcp"`

              default: gcp

            - `project_number: string`

          - `Oidc object`

            Asserting party: a customer-registered OIDC federation issuer.

            - `type: optional "oidc"`

              default: oidc

            - `issuer: optional string or null`

              The federation issuer's URL. Null when the presented credential failed verification.

        - `ip_address: optional string or null`

        - `subject: optional string or null`

          The provider's verified identifier for the caller; its form depends on the provider.

        - `user_agent: optional string or null`

      - `AttestedDeviceActor object`

        An attested mobile device authenticated via Apple App Attest.

        - `type: optional "attested_device_actor"`

          default: attested_device_actor

        - `external_client_id: string`

        - `kid_hash: string`

        - `ip_address: optional string or null`

        - `user_agent: optional string or null`

    - `design_project_id: string`

      The Design project that was restored, e.g. "design_proj_01HX...".

    - `id: optional string`

      Unique identifier for the activity e.g. 'activity_abcd1234'

    - `created_at: optional string`

      When this activity occurred.

      format: date-time

    - `organization_id: optional string or null`

      Organization ID this activity is associated with

    - `organization_uuid: optional string or null`

      Organization UUID where the activity occurred. Null when the activity is not tied to an organization (for example, login and logout events or calls to the Compliance API).

    - `project_type: optional string or null`

      The project's type: "project", "template", or "design_system".

  - `DesignProjectViewed object`

    A Claude Design project's content was read. The surface field records which kind of read — a project open, a full-content read, a single-file read, a saved-version read, or an export request. The actor is the reader.

    This activity type is retired: project content reads are no longer
    recorded. Events of this type may still appear in feeds for reads that
    occurred while it was active.

    - `type: optional "design_project_viewed"`

      default: design_project_viewed

    - `actor: APIActor or UserActor or UnauthenticatedUserActor or 9 more`

      - `APIActor object`

        - `type: optional "api_actor"`

          default: api_actor

        - `api_key_id: string`

        - `ip_address: string`

        - `user_agent: string`

      - `UserActor object`

        - `type: optional "user_actor"`

          default: user_actor

        - `email_address: string`

          format: email

        - `ip_address: string`

        - `user_agent: string`

        - `user_id: string`

      - `UnauthenticatedUserActor object`

        - `type: optional "unauthenticated_user_actor"`

          default: unauthenticated_user_actor

        - `ip_address: string`

        - `user_agent: string`

        - `unauthenticated_email_address: optional string or null`

          format: email

      - `AnthropicActor object`

        - `type: optional "anthropic_actor"`

          default: anthropic_actor

        - `email_address: optional string or null`

          format: email

      - `SystemActor object`

        Automated background processing performed by Anthropic systems, acting
        without a user or customer credential.

        - `type: optional "system_actor"`

          default: system_actor

        - `service: optional string or null`

          Name of the automated process that performed the action, when known.

      - `AgentActor object`

        An agent acting under its own identity rather than a user's.

        - `type: optional "agent_actor"`

          default: agent_actor

        - `agent_id: string`

          The agent's ID, such as "cagt_01HX...".

      - `AdminAPIKeyActor object`

        - `type: optional "admin_api_key_actor"`

          default: admin_api_key_actor

        - `admin_api_key_id: string`

        - `ip_address: string`

        - `user_agent: string`

      - `ServiceAccountActor object`

        - `type: optional "service_account_actor"`

          default: service_account_actor

        - `ip_address: string`

        - `service_account_id: string`

        - `user_agent: string`

      - `ScimDirectorySyncActor object`

        - `type: optional "scim_directory_sync_actor"`

          default: scim_directory_sync_actor

        - `directory_id: string`

        - `workos_event_id: string`

        - `idp_connection_type: optional string or null`

      - `FederatedIdentityActor object`

        A federated external workload authenticated via a verified OIDC token.

        Carries the verified issuer, subject, and audience claims from the
        presented JWT.

        - `type: optional "federated_identity_actor"`

          default: federated_identity_actor

        - `issuer: string`

        - `subject: string`

        - `audience: optional array of string`

        - `ip_address: optional string or null`

        - `user_agent: optional string or null`

      - `FederatedActor object`

        An external identity asserted by a trusted provider — a cloud-provider
        gateway or a customer-registered federation issuer — acting without an
        Anthropic-provisioned account or service account.

        - `type: optional "federated_actor"`

          default: federated_actor

        - `provider: Aws or Azure or Gcp or Oidc`

          - `Aws object`

            Asserting party: the AWS account the organization is bound to.

            - `type: optional "aws"`

              default: aws

            - `account_id: string`

            - `signed_principal: string`

              The AWS-signed ARN of the IAM principal that requested the token.

          - `Azure object`

            Asserting party: the Azure subscription the organization is bound to.

            - `type: optional "azure"`

              default: azure

            - `subscription_id: string`

          - `Gcp object`

            Asserting party: the GCP project the organization is bound to.

            - `type: optional "gcp"`

              default: gcp

            - `project_number: string`

          - `Oidc object`

            Asserting party: a customer-registered OIDC federation issuer.

            - `type: optional "oidc"`

              default: oidc

            - `issuer: optional string or null`

              The federation issuer's URL. Null when the presented credential failed verification.

        - `ip_address: optional string or null`

        - `subject: optional string or null`

          The provider's verified identifier for the caller; its form depends on the provider.

        - `user_agent: optional string or null`

      - `AttestedDeviceActor object`

        An attested mobile device authenticated via Apple App Attest.

        - `type: optional "attested_device_actor"`

          default: attested_device_actor

        - `external_client_id: string`

        - `kid_hash: string`

        - `ip_address: optional string or null`

        - `user_agent: optional string or null`

    - `design_project_id: string`

      The Design project whose content was read, e.g. "design_proj_01HX...".

    - `surface: string`

      Which read surface recorded this open: "project" (the project was opened), "project_data" (the project's full contents were read or made readable — either a direct data read, which also includes the project's conversations when the reader's access extends to them, or a render-token request, which exposes the project's files for the token's lifetime; the two share this value and are not distinguished), "file" (one of the project's files was read), "version" (a saved version of the project's files, including their contents, was read — version-history browsing that lists names without contents is not recorded), or "export" (an authenticated export of the project's contents was requested).

    - `id: optional string`

      Unique identifier for the activity e.g. 'activity_abcd1234'

    - `access_via: optional string or null`

      How the viewer was authorized to open the project: "owner" (the project's owner), "member_grant" (an individually invited member), "org_link" (org-wide link sharing), "trusted_service" (an authorized agent), or "design_system_reference" (an indirect read of a design system through a project that uses it).

    - `created_at: optional string`

      When this activity occurred.

      format: date-time

    - `organization_id: optional string or null`

      Organization ID this activity is associated with

    - `organization_uuid: optional string or null`

      Organization UUID where the activity occurred. Null when the activity is not tied to an organization (for example, login and logout events or calls to the Compliance API).

    - `project_type: optional string or null`

      The project's type: "project", "template", or "design_system".

  - `DesignSystemsMigrationStarted object`

    A member started a migration run that publishes Claude Design projects, of the types listed in project_types, as claude.ai artifacts.

    - `type: optional "design_systems_migration_started"`

      default: design_systems_migration_started

    - `actor: APIActor or UserActor or UnauthenticatedUserActor or 9 more`

      - `APIActor object`

        - `type: optional "api_actor"`

          default: api_actor

        - `api_key_id: string`

        - `ip_address: string`

        - `user_agent: string`

      - `UserActor object`

        - `type: optional "user_actor"`

          default: user_actor

        - `email_address: string`

          format: email

        - `ip_address: string`

        - `user_agent: string`

        - `user_id: string`

      - `UnauthenticatedUserActor object`

        - `type: optional "unauthenticated_user_actor"`

          default: unauthenticated_user_actor

        - `ip_address: string`

        - `user_agent: string`

        - `unauthenticated_email_address: optional string or null`

          format: email

      - `AnthropicActor object`

        - `type: optional "anthropic_actor"`

          default: anthropic_actor

        - `email_address: optional string or null`

          format: email

      - `SystemActor object`

        Automated background processing performed by Anthropic systems, acting
        without a user or customer credential.

        - `type: optional "system_actor"`

          default: system_actor

        - `service: optional string or null`

          Name of the automated process that performed the action, when known.

      - `AgentActor object`

        An agent acting under its own identity rather than a user's.

        - `type: optional "agent_actor"`

          default: agent_actor

        - `agent_id: string`

          The agent's ID, such as "cagt_01HX...".

      - `AdminAPIKeyActor object`

        - `type: optional "admin_api_key_actor"`

          default: admin_api_key_actor

        - `admin_api_key_id: string`

        - `ip_address: string`

        - `user_agent: string`

      - `ServiceAccountActor object`

        - `type: optional "service_account_actor"`

          default: service_account_actor

        - `ip_address: string`

        - `service_account_id: string`

        - `user_agent: string`

      - `ScimDirectorySyncActor object`

        - `type: optional "scim_directory_sync_actor"`

          default: scim_directory_sync_actor

        - `directory_id: string`

        - `workos_event_id: string`

        - `idp_connection_type: optional string or null`

      - `FederatedIdentityActor object`

        A federated external workload authenticated via a verified OIDC token.

        Carries the verified issuer, subject, and audience claims from the
        presented JWT.

        - `type: optional "federated_identity_actor"`

          default: federated_identity_actor

        - `issuer: string`

        - `subject: string`

        - `audience: optional array of string`

        - `ip_address: optional string or null`

        - `user_agent: optional string or null`

      - `FederatedActor object`

        An external identity asserted by a trusted provider — a cloud-provider
        gateway or a customer-registered federation issuer — acting without an
        Anthropic-provisioned account or service account.

        - `type: optional "federated_actor"`

          default: federated_actor

        - `provider: Aws or Azure or Gcp or Oidc`

          - `Aws object`

            Asserting party: the AWS account the organization is bound to.

            - `type: optional "aws"`

              default: aws

            - `account_id: string`

            - `signed_principal: string`

              The AWS-signed ARN of the IAM principal that requested the token.

          - `Azure object`

            Asserting party: the Azure subscription the organization is bound to.

            - `type: optional "azure"`

              default: azure

            - `subscription_id: string`

          - `Gcp object`

            Asserting party: the GCP project the organization is bound to.

            - `type: optional "gcp"`

              default: gcp

            - `project_number: string`

          - `Oidc object`

            Asserting party: a customer-registered OIDC federation issuer.

            - `type: optional "oidc"`

              default: oidc

            - `issuer: optional string or null`

              The federation issuer's URL. Null when the presented credential failed verification.

        - `ip_address: optional string or null`

        - `subject: optional string or null`

          The provider's verified identifier for the caller; its form depends on the provider.

        - `user_agent: optional string or null`

      - `AttestedDeviceActor object`

        An attested mobile device authenticated via Apple App Attest.

        - `type: optional "attested_device_actor"`

          default: attested_device_actor

        - `external_client_id: string`

        - `kid_hash: string`

        - `ip_address: optional string or null`

        - `user_agent: optional string or null`

    - `design_systems_migration_id: string`

      The migration that was started, e.g. "dsmg_01HX...". Each design_project_artifact_published activity the migration causes carries the same value.

    - `id: optional string`

      Unique identifier for the activity e.g. 'activity_abcd1234'

    - `created_at: optional string`

      When this activity occurred.

      format: date-time

    - `omits_unsupported_files: optional boolean or null`

      True when the member who started a migration of the whole organization chose to publish projects without the files a claude.ai artifact cannot hold, where those files were all that kept a project from being published whole. Otherwise absent, including on activities recorded before this field existed. A migration can leave files out in other ways that this field does not record.

    - `organization_id: optional string or null`

      Organization ID this activity is associated with

    - `organization_uuid: optional string or null`

      Organization UUID where the activity occurred. Null when the activity is not tied to an organization (for example, login and logout events or calls to the Compliance API).

    - `project_types: optional array of string`

      The types of Claude Design project the migration covers: any of "design_system", "template" and "project". Empty on activities recorded before this field existed.

  - `DesignSystemsMigrationStopRequested object`

    A member asked to stop a migration of Claude Design projects to claude.ai artifacts before it ended: from then on the migration starts publishing no further projects and does not interrupt any it is already publishing. Only an accepted request is recorded, and at most one for each migration.

    - `type: optional "design_systems_migration_stop_requested"`

      default: design_systems_migration_stop_requested

    - `actor: APIActor or UserActor or UnauthenticatedUserActor or 9 more`

      - `APIActor object`

        - `type: optional "api_actor"`

          default: api_actor

        - `api_key_id: string`

        - `ip_address: string`

        - `user_agent: string`

      - `UserActor object`

        - `type: optional "user_actor"`

          default: user_actor

        - `email_address: string`

          format: email

        - `ip_address: string`

        - `user_agent: string`

        - `user_id: string`

      - `UnauthenticatedUserActor object`

        - `type: optional "unauthenticated_user_actor"`

          default: unauthenticated_user_actor

        - `ip_address: string`

        - `user_agent: string`

        - `unauthenticated_email_address: optional string or null`

          format: email

      - `AnthropicActor object`

        - `type: optional "anthropic_actor"`

          default: anthropic_actor

        - `email_address: optional string or null`

          format: email

      - `SystemActor object`

        Automated background processing performed by Anthropic systems, acting
        without a user or customer credential.

        - `type: optional "system_actor"`

          default: system_actor

        - `service: optional string or null`

          Name of the automated process that performed the action, when known.

      - `AgentActor object`

        An agent acting under its own identity rather than a user's.

        - `type: optional "agent_actor"`

          default: agent_actor

        - `agent_id: string`

          The agent's ID, such as "cagt_01HX...".

      - `AdminAPIKeyActor object`

        - `type: optional "admin_api_key_actor"`

          default: admin_api_key_actor

        - `admin_api_key_id: string`

        - `ip_address: string`

        - `user_agent: string`

      - `ServiceAccountActor object`

        - `type: optional "service_account_actor"`

          default: service_account_actor

        - `ip_address: string`

        - `service_account_id: string`

        - `user_agent: string`

      - `ScimDirectorySyncActor object`

        - `type: optional "scim_directory_sync_actor"`

          default: scim_directory_sync_actor

        - `directory_id: string`

        - `workos_event_id: string`

        - `idp_connection_type: optional string or null`

      - `FederatedIdentityActor object`

        A federated external workload authenticated via a verified OIDC token.

        Carries the verified issuer, subject, and audience claims from the
        presented JWT.

        - `type: optional "federated_identity_actor"`

          default: federated_identity_actor

        - `issuer: string`

        - `subject: string`

        - `audience: optional array of string`

        - `ip_address: optional string or null`

        - `user_agent: optional string or null`

      - `FederatedActor object`

        An external identity asserted by a trusted provider — a cloud-provider
        gateway or a customer-registered federation issuer — acting without an
        Anthropic-provisioned account or service account.

        - `type: optional "federated_actor"`

          default: federated_actor

        - `provider: Aws or Azure or Gcp or Oidc`

          - `Aws object`

            Asserting party: the AWS account the organization is bound to.

            - `type: optional "aws"`

              default: aws

            - `account_id: string`

            - `signed_principal: string`

              The AWS-signed ARN of the IAM principal that requested the token.

          - `Azure object`

            Asserting party: the Azure subscription the organization is bound to.

            - `type: optional "azure"`

              default: azure

            - `subscription_id: string`

          - `Gcp object`

            Asserting party: the GCP project the organization is bound to.

            - `type: optional "gcp"`

              default: gcp

            - `project_number: string`

          - `Oidc object`

            Asserting party: a customer-registered OIDC federation issuer.

            - `type: optional "oidc"`

              default: oidc

            - `issuer: optional string or null`

              The federation issuer's URL. Null when the presented credential failed verification.

        - `ip_address: optional string or null`

        - `subject: optional string or null`

          The provider's verified identifier for the caller; its form depends on the provider.

        - `user_agent: optional string or null`

      - `AttestedDeviceActor object`

        An attested mobile device authenticated via Apple App Attest.

        - `type: optional "attested_device_actor"`

          default: attested_device_actor

        - `external_client_id: string`

        - `kid_hash: string`

        - `ip_address: optional string or null`

        - `user_agent: optional string or null`

    - `design_systems_migration_id: string`

      The migration that the member asked to stop, as named by its design_systems_migration_started activity, e.g. "dsmg_01HX...".

    - `id: optional string`

      Unique identifier for the activity e.g. 'activity_abcd1234'

    - `created_at: optional string`

      When this activity occurred.

      format: date-time

    - `organization_id: optional string or null`

      Organization ID this activity is associated with

    - `organization_uuid: optional string or null`

      Organization UUID where the activity occurred. Null when the activity is not tied to an organization (for example, login and logout events or calls to the Compliance API).

  - `DesktopExtensionAllowlisted object`

    A desktop extension was added to an org's allowlist.

    - `type: optional "desktop_extension_allowlisted"`

      default: desktop_extension_allowlisted

    - `actor: APIActor or UserActor or UnauthenticatedUserActor or 9 more`

      - `APIActor object`

        - `type: optional "api_actor"`

          default: api_actor

        - `api_key_id: string`

        - `ip_address: string`

        - `user_agent: string`

      - `UserActor object`

        - `type: optional "user_actor"`

          default: user_actor

        - `email_address: string`

          format: email

        - `ip_address: string`

        - `user_agent: string`

        - `user_id: string`

      - `UnauthenticatedUserActor object`

        - `type: optional "unauthenticated_user_actor"`

          default: unauthenticated_user_actor

        - `ip_address: string`

        - `user_agent: string`

        - `unauthenticated_email_address: optional string or null`

          format: email

      - `AnthropicActor object`

        - `type: optional "anthropic_actor"`

          default: anthropic_actor

        - `email_address: optional string or null`

          format: email

      - `SystemActor object`

        Automated background processing performed by Anthropic systems, acting
        without a user or customer credential.

        - `type: optional "system_actor"`

          default: system_actor

        - `service: optional string or null`

          Name of the automated process that performed the action, when known.

      - `AgentActor object`

        An agent acting under its own identity rather than a user's.

        - `type: optional "agent_actor"`

          default: agent_actor

        - `agent_id: string`

          The agent's ID, such as "cagt_01HX...".

      - `AdminAPIKeyActor object`

        - `type: optional "admin_api_key_actor"`

          default: admin_api_key_actor

        - `admin_api_key_id: string`

        - `ip_address: string`

        - `user_agent: string`

      - `ServiceAccountActor object`

        - `type: optional "service_account_actor"`

          default: service_account_actor

        - `ip_address: string`

        - `service_account_id: string`

        - `user_agent: string`

      - `ScimDirectorySyncActor object`

        - `type: optional "scim_directory_sync_actor"`

          default: scim_directory_sync_actor

        - `directory_id: string`

        - `workos_event_id: string`

        - `idp_connection_type: optional string or null`

      - `FederatedIdentityActor object`

        A federated external workload authenticated via a verified OIDC token.

        Carries the verified issuer, subject, and audience claims from the
        presented JWT.

        - `type: optional "federated_identity_actor"`

          default: federated_identity_actor

        - `issuer: string`

        - `subject: string`

        - `audience: optional array of string`

        - `ip_address: optional string or null`

        - `user_agent: optional string or null`

      - `FederatedActor object`

        An external identity asserted by a trusted provider — a cloud-provider
        gateway or a customer-registered federation issuer — acting without an
        Anthropic-provisioned account or service account.

        - `type: optional "federated_actor"`

          default: federated_actor

        - `provider: Aws or Azure or Gcp or Oidc`

          - `Aws object`

            Asserting party: the AWS account the organization is bound to.

            - `type: optional "aws"`

              default: aws

            - `account_id: string`

            - `signed_principal: string`

              The AWS-signed ARN of the IAM principal that requested the token.

          - `Azure object`

            Asserting party: the Azure subscription the organization is bound to.

            - `type: optional "azure"`

              default: azure

            - `subscription_id: string`

          - `Gcp object`

            Asserting party: the GCP project the organization is bound to.

            - `type: optional "gcp"`

              default: gcp

            - `project_number: string`

          - `Oidc object`

            Asserting party: a customer-registered OIDC federation issuer.

            - `type: optional "oidc"`

              default: oidc

            - `issuer: optional string or null`

              The federation issuer's URL. Null when the presented credential failed verification.

        - `ip_address: optional string or null`

        - `subject: optional string or null`

          The provider's verified identifier for the caller; its form depends on the provider.

        - `user_agent: optional string or null`

      - `AttestedDeviceActor object`

        An attested mobile device authenticated via Apple App Attest.

        - `type: optional "attested_device_actor"`

          default: attested_device_actor

        - `external_client_id: string`

        - `kid_hash: string`

        - `ip_address: optional string or null`

        - `user_agent: optional string or null`

    - `extension_id: string`

      Allowlisted DXT extension ID

    - `id: optional string`

      Unique identifier for the activity e.g. 'activity_abcd1234'

    - `attestations: optional array of object`

      Legal attestations given with this change, such as "safe_for_phi"; empty when the request carried none.

      - `type: string`

        Attestation type, such as "safe_for_phi" (acceptance of the HIPAA notice shown for the change).

      - `content_hash: string`

        Digest of the legal text that was accepted, identifying its version, as the actor's client reported it (not verified against a known document).

    - `created_at: optional string`

      When this activity occurred.

      format: date-time

    - `organization_id: optional string or null`

      Organization ID this activity is associated with

    - `organization_uuid: optional string or null`

      Organization UUID where the activity occurred. Null when the activity is not tied to an organization (for example, login and logout events or calls to the Compliance API).

  - `DesktopExtensionBlocklisted object`

    A desktop extension was added to the global blocklist.

    - `type: optional "desktop_extension_blocklisted"`

      default: desktop_extension_blocklisted

    - `actor: APIActor or UserActor or UnauthenticatedUserActor or 9 more`

      - `APIActor object`

        - `type: optional "api_actor"`

          default: api_actor

        - `api_key_id: string`

        - `ip_address: string`

        - `user_agent: string`

      - `UserActor object`

        - `type: optional "user_actor"`

          default: user_actor

        - `email_address: string`

          format: email

        - `ip_address: string`

        - `user_agent: string`

        - `user_id: string`

      - `UnauthenticatedUserActor object`

        - `type: optional "unauthenticated_user_actor"`

          default: unauthenticated_user_actor

        - `ip_address: string`

        - `user_agent: string`

        - `unauthenticated_email_address: optional string or null`

          format: email

      - `AnthropicActor object`

        - `type: optional "anthropic_actor"`

          default: anthropic_actor

        - `email_address: optional string or null`

          format: email

      - `SystemActor object`

        Automated background processing performed by Anthropic systems, acting
        without a user or customer credential.

        - `type: optional "system_actor"`

          default: system_actor

        - `service: optional string or null`

          Name of the automated process that performed the action, when known.

      - `AgentActor object`

        An agent acting under its own identity rather than a user's.

        - `type: optional "agent_actor"`

          default: agent_actor

        - `agent_id: string`

          The agent's ID, such as "cagt_01HX...".

      - `AdminAPIKeyActor object`

        - `type: optional "admin_api_key_actor"`

          default: admin_api_key_actor

        - `admin_api_key_id: string`

        - `ip_address: string`

        - `user_agent: string`

      - `ServiceAccountActor object`

        - `type: optional "service_account_actor"`

          default: service_account_actor

        - `ip_address: string`

        - `service_account_id: string`

        - `user_agent: string`

      - `ScimDirectorySyncActor object`

        - `type: optional "scim_directory_sync_actor"`

          default: scim_directory_sync_actor

        - `directory_id: string`

        - `workos_event_id: string`

        - `idp_connection_type: optional string or null`

      - `FederatedIdentityActor object`

        A federated external workload authenticated via a verified OIDC token.

        Carries the verified issuer, subject, and audience claims from the
        presented JWT.

        - `type: optional "federated_identity_actor"`

          default: federated_identity_actor

        - `issuer: string`

        - `subject: string`

        - `audience: optional array of string`

        - `ip_address: optional string or null`

        - `user_agent: optional string or null`

      - `FederatedActor object`

        An external identity asserted by a trusted provider — a cloud-provider
        gateway or a customer-registered federation issuer — acting without an
        Anthropic-provisioned account or service account.

        - `type: optional "federated_actor"`

          default: federated_actor

        - `provider: Aws or Azure or Gcp or Oidc`

          - `Aws object`

            Asserting party: the AWS account the organization is bound to.

            - `type: optional "aws"`

              default: aws

            - `account_id: string`

            - `signed_principal: string`

              The AWS-signed ARN of the IAM principal that requested the token.

          - `Azure object`

            Asserting party: the Azure subscription the organization is bound to.

            - `type: optional "azure"`

              default: azure

            - `subscription_id: string`

          - `Gcp object`

            Asserting party: the GCP project the organization is bound to.

            - `type: optional "gcp"`

              default: gcp

            - `project_number: string`

          - `Oidc object`

            Asserting party: a customer-registered OIDC federation issuer.

            - `type: optional "oidc"`

              default: oidc

            - `issuer: optional string or null`

              The federation issuer's URL. Null when the presented credential failed verification.

        - `ip_address: optional string or null`

        - `subject: optional string or null`

          The provider's verified identifier for the caller; its form depends on the provider.

        - `user_agent: optional string or null`

      - `AttestedDeviceActor object`

        An attested mobile device authenticated via Apple App Attest.

        - `type: optional "attested_device_actor"`

          default: attested_device_actor

        - `external_client_id: string`

        - `kid_hash: string`

        - `ip_address: optional string or null`

        - `user_agent: optional string or null`

    - `extension_id: string`

      Blocklisted DXT extension ID

    - `id: optional string`

      Unique identifier for the activity e.g. 'activity_abcd1234'

    - `created_at: optional string`

      When this activity occurred.

      format: date-time

    - `organization_id: optional string or null`

      Organization ID this activity is associated with

    - `organization_uuid: optional string or null`

      Organization UUID where the activity occurred. Null when the activity is not tied to an organization (for example, login and logout events or calls to the Compliance API).

  - `DesktopExtensionDeleted object`

    A desktop extension was deleted, either globally by an admin or org-scoped by an org owner.

    - `type: optional "desktop_extension_deleted"`

      default: desktop_extension_deleted

    - `actor: APIActor or UserActor or UnauthenticatedUserActor or 9 more`

      - `APIActor object`

        - `type: optional "api_actor"`

          default: api_actor

        - `api_key_id: string`

        - `ip_address: string`

        - `user_agent: string`

      - `UserActor object`

        - `type: optional "user_actor"`

          default: user_actor

        - `email_address: string`

          format: email

        - `ip_address: string`

        - `user_agent: string`

        - `user_id: string`

      - `UnauthenticatedUserActor object`

        - `type: optional "unauthenticated_user_actor"`

          default: unauthenticated_user_actor

        - `ip_address: string`

        - `user_agent: string`

        - `unauthenticated_email_address: optional string or null`

          format: email

      - `AnthropicActor object`

        - `type: optional "anthropic_actor"`

          default: anthropic_actor

        - `email_address: optional string or null`

          format: email

      - `SystemActor object`

        Automated background processing performed by Anthropic systems, acting
        without a user or customer credential.

        - `type: optional "system_actor"`

          default: system_actor

        - `service: optional string or null`

          Name of the automated process that performed the action, when known.

      - `AgentActor object`

        An agent acting under its own identity rather than a user's.

        - `type: optional "agent_actor"`

          default: agent_actor

        - `agent_id: string`

          The agent's ID, such as "cagt_01HX...".

      - `AdminAPIKeyActor object`

        - `type: optional "admin_api_key_actor"`

          default: admin_api_key_actor

        - `admin_api_key_id: string`

        - `ip_address: string`

        - `user_agent: string`

      - `ServiceAccountActor object`

        - `type: optional "service_account_actor"`

          default: service_account_actor

        - `ip_address: string`

        - `service_account_id: string`

        - `user_agent: string`

      - `ScimDirectorySyncActor object`

        - `type: optional "scim_directory_sync_actor"`

          default: scim_directory_sync_actor

        - `directory_id: string`

        - `workos_event_id: string`

        - `idp_connection_type: optional string or null`

      - `FederatedIdentityActor object`

        A federated external workload authenticated via a verified OIDC token.

        Carries the verified issuer, subject, and audience claims from the
        presented JWT.

        - `type: optional "federated_identity_actor"`

          default: federated_identity_actor

        - `issuer: string`

        - `subject: string`

        - `audience: optional array of string`

        - `ip_address: optional string or null`

        - `user_agent: optional string or null`

      - `FederatedActor object`

        An external identity asserted by a trusted provider — a cloud-provider
        gateway or a customer-registered federation issuer — acting without an
        Anthropic-provisioned account or service account.

        - `type: optional "federated_actor"`

          default: federated_actor

        - `provider: Aws or Azure or Gcp or Oidc`

          - `Aws object`

            Asserting party: the AWS account the organization is bound to.

            - `type: optional "aws"`

              default: aws

            - `account_id: string`

            - `signed_principal: string`

              The AWS-signed ARN of the IAM principal that requested the token.

          - `Azure object`

            Asserting party: the Azure subscription the organization is bound to.

            - `type: optional "azure"`

              default: azure

            - `subscription_id: string`

          - `Gcp object`

            Asserting party: the GCP project the organization is bound to.

            - `type: optional "gcp"`

              default: gcp

            - `project_number: string`

          - `Oidc object`

            Asserting party: a customer-registered OIDC federation issuer.

            - `type: optional "oidc"`

              default: oidc

            - `issuer: optional string or null`

              The federation issuer's URL. Null when the presented credential failed verification.

        - `ip_address: optional string or null`

        - `subject: optional string or null`

          The provider's verified identifier for the caller; its form depends on the provider.

        - `user_agent: optional string or null`

      - `AttestedDeviceActor object`

        An attested mobile device authenticated via Apple App Attest.

        - `type: optional "attested_device_actor"`

          default: attested_device_actor

        - `external_client_id: string`

        - `kid_hash: string`

        - `ip_address: optional string or null`

        - `user_agent: optional string or null`

    - `extension_id: string`

      DXT extension ID

    - `id: optional string`

      Unique identifier for the activity e.g. 'activity_abcd1234'

    - `created_at: optional string`

      When this activity occurred.

      format: date-time

    - `organization_id: optional string or null`

      Organization ID this activity is associated with

    - `organization_uuid: optional string or null`

      Organization UUID where the activity occurred. Null when the activity is not tied to an organization (for example, login and logout events or calls to the Compliance API).

    - `version: optional string or null`

      Specific version deleted (null if all versions)

  - `DesktopExtensionRemovedFromAllowlist object`

    A desktop extension was removed from an org's allowlist.

    - `type: optional "desktop_extension_removed_from_allowlist"`

      default: desktop_extension_removed_from_allowlist

    - `actor: APIActor or UserActor or UnauthenticatedUserActor or 9 more`

      - `APIActor object`

        - `type: optional "api_actor"`

          default: api_actor

        - `api_key_id: string`

        - `ip_address: string`

        - `user_agent: string`

      - `UserActor object`

        - `type: optional "user_actor"`

          default: user_actor

        - `email_address: string`

          format: email

        - `ip_address: string`

        - `user_agent: string`

        - `user_id: string`

      - `UnauthenticatedUserActor object`

        - `type: optional "unauthenticated_user_actor"`

          default: unauthenticated_user_actor

        - `ip_address: string`

        - `user_agent: string`

        - `unauthenticated_email_address: optional string or null`

          format: email

      - `AnthropicActor object`

        - `type: optional "anthropic_actor"`

          default: anthropic_actor

        - `email_address: optional string or null`

          format: email

      - `SystemActor object`

        Automated background processing performed by Anthropic systems, acting
        without a user or customer credential.

        - `type: optional "system_actor"`

          default: system_actor

        - `service: optional string or null`

          Name of the automated process that performed the action, when known.

      - `AgentActor object`

        An agent acting under its own identity rather than a user's.

        - `type: optional "agent_actor"`

          default: agent_actor

        - `agent_id: string`

          The agent's ID, such as "cagt_01HX...".

      - `AdminAPIKeyActor object`

        - `type: optional "admin_api_key_actor"`

          default: admin_api_key_actor

        - `admin_api_key_id: string`

        - `ip_address: string`

        - `user_agent: string`

      - `ServiceAccountActor object`

        - `type: optional "service_account_actor"`

          default: service_account_actor

        - `ip_address: string`

        - `service_account_id: string`

        - `user_agent: string`

      - `ScimDirectorySyncActor object`

        - `type: optional "scim_directory_sync_actor"`

          default: scim_directory_sync_actor

        - `directory_id: string`

        - `workos_event_id: string`

        - `idp_connection_type: optional string or null`

      - `FederatedIdentityActor object`

        A federated external workload authenticated via a verified OIDC token.

        Carries the verified issuer, subject, and audience claims from the
        presented JWT.

        - `type: optional "federated_identity_actor"`

          default: federated_identity_actor

        - `issuer: string`

        - `subject: string`

        - `audience: optional array of string`

        - `ip_address: optional string or null`

        - `user_agent: optional string or null`

      - `FederatedActor object`

        An external identity asserted by a trusted provider — a cloud-provider
        gateway or a customer-registered federation issuer — acting without an
        Anthropic-provisioned account or service account.

        - `type: optional "federated_actor"`

          default: federated_actor

        - `provider: Aws or Azure or Gcp or Oidc`

          - `Aws object`

            Asserting party: the AWS account the organization is bound to.

            - `type: optional "aws"`

              default: aws

            - `account_id: string`

            - `signed_principal: string`

              The AWS-signed ARN of the IAM principal that requested the token.

          - `Azure object`

            Asserting party: the Azure subscription the organization is bound to.

            - `type: optional "azure"`

              default: azure

            - `subscription_id: string`

          - `Gcp object`

            Asserting party: the GCP project the organization is bound to.

            - `type: optional "gcp"`

              default: gcp

            - `project_number: string`

          - `Oidc object`

            Asserting party: a customer-registered OIDC federation issuer.

            - `type: optional "oidc"`

              default: oidc

            - `issuer: optional string or null`

              The federation issuer's URL. Null when the presented credential failed verification.

        - `ip_address: optional string or null`

        - `subject: optional string or null`

          The provider's verified identifier for the caller; its form depends on the provider.

        - `user_agent: optional string or null`

      - `AttestedDeviceActor object`

        An attested mobile device authenticated via Apple App Attest.

        - `type: optional "attested_device_actor"`

          default: attested_device_actor

        - `external_client_id: string`

        - `kid_hash: string`

        - `ip_address: optional string or null`

        - `user_agent: optional string or null`

    - `extension_id: string`

      DXT extension ID removed from allowlist

    - `id: optional string`

      Unique identifier for the activity e.g. 'activity_abcd1234'

    - `created_at: optional string`

      When this activity occurred.

      format: date-time

    - `organization_id: optional string or null`

      Organization ID this activity is associated with

    - `organization_uuid: optional string or null`

      Organization UUID where the activity occurred. Null when the activity is not tied to an organization (for example, login and logout events or calls to the Compliance API).

  - `DesktopExtensionUnblocked object`

    A desktop extension was removed from the global blocklist.

    - `type: optional "desktop_extension_unblocked"`

      default: desktop_extension_unblocked

    - `actor: APIActor or UserActor or UnauthenticatedUserActor or 9 more`

      - `APIActor object`

        - `type: optional "api_actor"`

          default: api_actor

        - `api_key_id: string`

        - `ip_address: string`

        - `user_agent: string`

      - `UserActor object`

        - `type: optional "user_actor"`

          default: user_actor

        - `email_address: string`

          format: email

        - `ip_address: string`

        - `user_agent: string`

        - `user_id: string`

      - `UnauthenticatedUserActor object`

        - `type: optional "unauthenticated_user_actor"`

          default: unauthenticated_user_actor

        - `ip_address: string`

        - `user_agent: string`

        - `unauthenticated_email_address: optional string or null`

          format: email

      - `AnthropicActor object`

        - `type: optional "anthropic_actor"`

          default: anthropic_actor

        - `email_address: optional string or null`

          format: email

      - `SystemActor object`

        Automated background processing performed by Anthropic systems, acting
        without a user or customer credential.

        - `type: optional "system_actor"`

          default: system_actor

        - `service: optional string or null`

          Name of the automated process that performed the action, when known.

      - `AgentActor object`

        An agent acting under its own identity rather than a user's.

        - `type: optional "agent_actor"`

          default: agent_actor

        - `agent_id: string`

          The agent's ID, such as "cagt_01HX...".

      - `AdminAPIKeyActor object`

        - `type: optional "admin_api_key_actor"`

          default: admin_api_key_actor

        - `admin_api_key_id: string`

        - `ip_address: string`

        - `user_agent: string`

      - `ServiceAccountActor object`

        - `type: optional "service_account_actor"`

          default: service_account_actor

        - `ip_address: string`

        - `service_account_id: string`

        - `user_agent: string`

      - `ScimDirectorySyncActor object`

        - `type: optional "scim_directory_sync_actor"`

          default: scim_directory_sync_actor

        - `directory_id: string`

        - `workos_event_id: string`

        - `idp_connection_type: optional string or null`

      - `FederatedIdentityActor object`

        A federated external workload authenticated via a verified OIDC token.

        Carries the verified issuer, subject, and audience claims from the
        presented JWT.

        - `type: optional "federated_identity_actor"`

          default: federated_identity_actor

        - `issuer: string`

        - `subject: string`

        - `audience: optional array of string`

        - `ip_address: optional string or null`

        - `user_agent: optional string or null`

      - `FederatedActor object`

        An external identity asserted by a trusted provider — a cloud-provider
        gateway or a customer-registered federation issuer — acting without an
        Anthropic-provisioned account or service account.

        - `type: optional "federated_actor"`

          default: federated_actor

        - `provider: Aws or Azure or Gcp or Oidc`

          - `Aws object`

            Asserting party: the AWS account the organization is bound to.

            - `type: optional "aws"`

              default: aws

            - `account_id: string`

            - `signed_principal: string`

              The AWS-signed ARN of the IAM principal that requested the token.

          - `Azure object`

            Asserting party: the Azure subscription the organization is bound to.

            - `type: optional "azure"`

              default: azure

            - `subscription_id: string`

          - `Gcp object`

            Asserting party: the GCP project the organization is bound to.

            - `type: optional "gcp"`

              default: gcp

            - `project_number: string`

          - `Oidc object`

            Asserting party: a customer-registered OIDC federation issuer.

            - `type: optional "oidc"`

              default: oidc

            - `issuer: optional string or null`

              The federation issuer's URL. Null when the presented credential failed verification.

        - `ip_address: optional string or null`

        - `subject: optional string or null`

          The provider's verified identifier for the caller; its form depends on the provider.

        - `user_agent: optional string or null`

      - `AttestedDeviceActor object`

        An attested mobile device authenticated via Apple App Attest.

        - `type: optional "attested_device_actor"`

          default: attested_device_actor

        - `external_client_id: string`

        - `kid_hash: string`

        - `ip_address: optional string or null`

        - `user_agent: optional string or null`

    - `extension_id: string`

      Unblocked DXT extension ID

    - `id: optional string`

      Unique identifier for the activity e.g. 'activity_abcd1234'

    - `created_at: optional string`

      When this activity occurred.

      format: date-time

    - `organization_id: optional string or null`

      Organization ID this activity is associated with

    - `organization_uuid: optional string or null`

      Organization UUID where the activity occurred. Null when the activity is not tied to an organization (for example, login and logout events or calls to the Compliance API).

  - `DesktopExtensionUploaded object`

    A desktop extension was uploaded, either globally by an admin or org-scoped by an org owner.

    - `type: optional "desktop_extension_uploaded"`

      default: desktop_extension_uploaded

    - `actor: APIActor or UserActor or UnauthenticatedUserActor or 9 more`

      - `APIActor object`

        - `type: optional "api_actor"`

          default: api_actor

        - `api_key_id: string`

        - `ip_address: string`

        - `user_agent: string`

      - `UserActor object`

        - `type: optional "user_actor"`

          default: user_actor

        - `email_address: string`

          format: email

        - `ip_address: string`

        - `user_agent: string`

        - `user_id: string`

      - `UnauthenticatedUserActor object`

        - `type: optional "unauthenticated_user_actor"`

          default: unauthenticated_user_actor

        - `ip_address: string`

        - `user_agent: string`

        - `unauthenticated_email_address: optional string or null`

          format: email

      - `AnthropicActor object`

        - `type: optional "anthropic_actor"`

          default: anthropic_actor

        - `email_address: optional string or null`

          format: email

      - `SystemActor object`

        Automated background processing performed by Anthropic systems, acting
        without a user or customer credential.

        - `type: optional "system_actor"`

          default: system_actor

        - `service: optional string or null`

          Name of the automated process that performed the action, when known.

      - `AgentActor object`

        An agent acting under its own identity rather than a user's.

        - `type: optional "agent_actor"`

          default: agent_actor

        - `agent_id: string`

          The agent's ID, such as "cagt_01HX...".

      - `AdminAPIKeyActor object`

        - `type: optional "admin_api_key_actor"`

          default: admin_api_key_actor

        - `admin_api_key_id: string`

        - `ip_address: string`

        - `user_agent: string`

      - `ServiceAccountActor object`

        - `type: optional "service_account_actor"`

          default: service_account_actor

        - `ip_address: string`

        - `service_account_id: string`

        - `user_agent: string`

      - `ScimDirectorySyncActor object`

        - `type: optional "scim_directory_sync_actor"`

          default: scim_directory_sync_actor

        - `directory_id: string`

        - `workos_event_id: string`

        - `idp_connection_type: optional string or null`

      - `FederatedIdentityActor object`

        A federated external workload authenticated via a verified OIDC token.

        Carries the verified issuer, subject, and audience claims from the
        presented JWT.

        - `type: optional "federated_identity_actor"`

          default: federated_identity_actor

        - `issuer: string`

        - `subject: string`

        - `audience: optional array of string`

        - `ip_address: optional string or null`

        - `user_agent: optional string or null`

      - `FederatedActor object`

        An external identity asserted by a trusted provider — a cloud-provider
        gateway or a customer-registered federation issuer — acting without an
        Anthropic-provisioned account or service account.

        - `type: optional "federated_actor"`

          default: federated_actor

        - `provider: Aws or Azure or Gcp or Oidc`

          - `Aws object`

            Asserting party: the AWS account the organization is bound to.

            - `type: optional "aws"`

              default: aws

            - `account_id: string`

            - `signed_principal: string`

              The AWS-signed ARN of the IAM principal that requested the token.

          - `Azure object`

            Asserting party: the Azure subscription the organization is bound to.

            - `type: optional "azure"`

              default: azure

            - `subscription_id: string`

          - `Gcp object`

            Asserting party: the GCP project the organization is bound to.

            - `type: optional "gcp"`

              default: gcp

            - `project_number: string`

          - `Oidc object`

            Asserting party: a customer-registered OIDC federation issuer.

            - `type: optional "oidc"`

              default: oidc

            - `issuer: optional string or null`

              The federation issuer's URL. Null when the presented credential failed verification.

        - `ip_address: optional string or null`

        - `subject: optional string or null`

          The provider's verified identifier for the caller; its form depends on the provider.

        - `user_agent: optional string or null`

      - `AttestedDeviceActor object`

        An attested mobile device authenticated via Apple App Attest.

        - `type: optional "attested_device_actor"`

          default: attested_device_actor

        - `external_client_id: string`

        - `kid_hash: string`

        - `ip_address: optional string or null`

        - `user_agent: optional string or null`

    - `extension_id: string`

      DXT extension ID

    - `version: string`

      Version string from the manifest

    - `id: optional string`

      Unique identifier for the activity e.g. 'activity_abcd1234'

    - `attestations: optional array of object`

      Legal attestations given with this change, such as "safe_for_phi"; empty when the request carried none.

      - `type: string`

        Attestation type, such as "safe_for_phi" (acceptance of the HIPAA notice shown for the change).

      - `content_hash: string`

        Digest of the legal text that was accepted, identifying its version, as the actor's client reported it (not verified against a known document).

    - `created_at: optional string`

      When this activity occurred.

      format: date-time

    - `organization_id: optional string or null`

      Organization ID this activity is associated with

    - `organization_uuid: optional string or null`

      Organization UUID where the activity occurred. Null when the activity is not tied to an organization (for example, login and logout events or calls to the Compliance API).

  - `DesktopExtensionVersionUploaded object`

    A new version of an existing org-owned desktop extension was uploaded.

    - `type: optional "desktop_extension_version_uploaded"`

      default: desktop_extension_version_uploaded

    - `actor: APIActor or UserActor or UnauthenticatedUserActor or 9 more`

      - `APIActor object`

        - `type: optional "api_actor"`

          default: api_actor

        - `api_key_id: string`

        - `ip_address: string`

        - `user_agent: string`

      - `UserActor object`

        - `type: optional "user_actor"`

          default: user_actor

        - `email_address: string`

          format: email

        - `ip_address: string`

        - `user_agent: string`

        - `user_id: string`

      - `UnauthenticatedUserActor object`

        - `type: optional "unauthenticated_user_actor"`

          default: unauthenticated_user_actor

        - `ip_address: string`

        - `user_agent: string`

        - `unauthenticated_email_address: optional string or null`

          format: email

      - `AnthropicActor object`

        - `type: optional "anthropic_actor"`

          default: anthropic_actor

        - `email_address: optional string or null`

          format: email

      - `SystemActor object`

        Automated background processing performed by Anthropic systems, acting
        without a user or customer credential.

        - `type: optional "system_actor"`

          default: system_actor

        - `service: optional string or null`

          Name of the automated process that performed the action, when known.

      - `AgentActor object`

        An agent acting under its own identity rather than a user's.

        - `type: optional "agent_actor"`

          default: agent_actor

        - `agent_id: string`

          The agent's ID, such as "cagt_01HX...".

      - `AdminAPIKeyActor object`

        - `type: optional "admin_api_key_actor"`

          default: admin_api_key_actor

        - `admin_api_key_id: string`

        - `ip_address: string`

        - `user_agent: string`

      - `ServiceAccountActor object`

        - `type: optional "service_account_actor"`

          default: service_account_actor

        - `ip_address: string`

        - `service_account_id: string`

        - `user_agent: string`

      - `ScimDirectorySyncActor object`

        - `type: optional "scim_directory_sync_actor"`

          default: scim_directory_sync_actor

        - `directory_id: string`

        - `workos_event_id: string`

        - `idp_connection_type: optional string or null`

      - `FederatedIdentityActor object`

        A federated external workload authenticated via a verified OIDC token.

        Carries the verified issuer, subject, and audience claims from the
        presented JWT.

        - `type: optional "federated_identity_actor"`

          default: federated_identity_actor

        - `issuer: string`

        - `subject: string`

        - `audience: optional array of string`

        - `ip_address: optional string or null`

        - `user_agent: optional string or null`

      - `FederatedActor object`

        An external identity asserted by a trusted provider — a cloud-provider
        gateway or a customer-registered federation issuer — acting without an
        Anthropic-provisioned account or service account.

        - `type: optional "federated_actor"`

          default: federated_actor

        - `provider: Aws or Azure or Gcp or Oidc`

          - `Aws object`

            Asserting party: the AWS account the organization is bound to.

            - `type: optional "aws"`

              default: aws

            - `account_id: string`

            - `signed_principal: string`

              The AWS-signed ARN of the IAM principal that requested the token.

          - `Azure object`

            Asserting party: the Azure subscription the organization is bound to.

            - `type: optional "azure"`

              default: azure

            - `subscription_id: string`

          - `Gcp object`

            Asserting party: the GCP project the organization is bound to.

            - `type: optional "gcp"`

              default: gcp

            - `project_number: string`

          - `Oidc object`

            Asserting party: a customer-registered OIDC federation issuer.

            - `type: optional "oidc"`

              default: oidc

            - `issuer: optional string or null`

              The federation issuer's URL. Null when the presented credential failed verification.

        - `ip_address: optional string or null`

        - `subject: optional string or null`

          The provider's verified identifier for the caller; its form depends on the provider.

        - `user_agent: optional string or null`

      - `AttestedDeviceActor object`

        An attested mobile device authenticated via Apple App Attest.

        - `type: optional "attested_device_actor"`

          default: attested_device_actor

        - `external_client_id: string`

        - `kid_hash: string`

        - `ip_address: optional string or null`

        - `user_agent: optional string or null`

    - `extension_id: string`

      DXT extension ID

    - `version: string`

      Version string from the manifest

    - `id: optional string`

      Unique identifier for the activity e.g. 'activity_abcd1234'

    - `attestations: optional array of object`

      Legal attestations given with this change, such as "safe_for_phi"; empty when the request carried none.

      - `type: string`

        Attestation type, such as "safe_for_phi" (acceptance of the HIPAA notice shown for the change).

      - `content_hash: string`

        Digest of the legal text that was accepted, identifying its version, as the actor's client reported it (not verified against a known document).

    - `created_at: optional string`

      When this activity occurred.

      format: date-time

    - `organization_id: optional string or null`

      Organization ID this activity is associated with

    - `organization_uuid: optional string or null`

      Organization UUID where the activity occurred. Null when the activity is not tied to an organization (for example, login and logout events or calls to the Compliance API).

  - `InferenceHooksConfigDeleted object`

    Inference hooks configuration was removed for the organization.

    - `type: optional "inference_hooks_config_deleted"`

      default: inference_hooks_config_deleted

    - `actor: APIActor or UserActor or UnauthenticatedUserActor or 9 more`

      - `APIActor object`

        - `type: optional "api_actor"`

          default: api_actor

        - `api_key_id: string`

        - `ip_address: string`

        - `user_agent: string`

      - `UserActor object`

        - `type: optional "user_actor"`

          default: user_actor

        - `email_address: string`

          format: email

        - `ip_address: string`

        - `user_agent: string`

        - `user_id: string`

      - `UnauthenticatedUserActor object`

        - `type: optional "unauthenticated_user_actor"`

          default: unauthenticated_user_actor

        - `ip_address: string`

        - `user_agent: string`

        - `unauthenticated_email_address: optional string or null`

          format: email

      - `AnthropicActor object`

        - `type: optional "anthropic_actor"`

          default: anthropic_actor

        - `email_address: optional string or null`

          format: email

      - `SystemActor object`

        Automated background processing performed by Anthropic systems, acting
        without a user or customer credential.

        - `type: optional "system_actor"`

          default: system_actor

        - `service: optional string or null`

          Name of the automated process that performed the action, when known.

      - `AgentActor object`

        An agent acting under its own identity rather than a user's.

        - `type: optional "agent_actor"`

          default: agent_actor

        - `agent_id: string`

          The agent's ID, such as "cagt_01HX...".

      - `AdminAPIKeyActor object`

        - `type: optional "admin_api_key_actor"`

          default: admin_api_key_actor

        - `admin_api_key_id: string`

        - `ip_address: string`

        - `user_agent: string`

      - `ServiceAccountActor object`

        - `type: optional "service_account_actor"`

          default: service_account_actor

        - `ip_address: string`

        - `service_account_id: string`

        - `user_agent: string`

      - `ScimDirectorySyncActor object`

        - `type: optional "scim_directory_sync_actor"`

          default: scim_directory_sync_actor

        - `directory_id: string`

        - `workos_event_id: string`

        - `idp_connection_type: optional string or null`

      - `FederatedIdentityActor object`

        A federated external workload authenticated via a verified OIDC token.

        Carries the verified issuer, subject, and audience claims from the
        presented JWT.

        - `type: optional "federated_identity_actor"`

          default: federated_identity_actor

        - `issuer: string`

        - `subject: string`

        - `audience: optional array of string`

        - `ip_address: optional string or null`

        - `user_agent: optional string or null`

      - `FederatedActor object`

        An external identity asserted by a trusted provider — a cloud-provider
        gateway or a customer-registered federation issuer — acting without an
        Anthropic-provisioned account or service account.

        - `type: optional "federated_actor"`

          default: federated_actor

        - `provider: Aws or Azure or Gcp or Oidc`

          - `Aws object`

            Asserting party: the AWS account the organization is bound to.

            - `type: optional "aws"`

              default: aws

            - `account_id: string`

            - `signed_principal: string`

              The AWS-signed ARN of the IAM principal that requested the token.

          - `Azure object`

            Asserting party: the Azure subscription the organization is bound to.

            - `type: optional "azure"`

              default: azure

            - `subscription_id: string`

          - `Gcp object`

            Asserting party: the GCP project the organization is bound to.

            - `type: optional "gcp"`

              default: gcp

            - `project_number: string`

          - `Oidc object`

            Asserting party: a customer-registered OIDC federation issuer.

            - `type: optional "oidc"`

              default: oidc

            - `issuer: optional string or null`

              The federation issuer's URL. Null when the presented credential failed verification.

        - `ip_address: optional string or null`

        - `subject: optional string or null`

          The provider's verified identifier for the caller; its form depends on the provider.

        - `user_agent: optional string or null`

      - `AttestedDeviceActor object`

        An attested mobile device authenticated via Apple App Attest.

        - `type: optional "attested_device_actor"`

          default: attested_device_actor

        - `external_client_id: string`

        - `kid_hash: string`

        - `ip_address: optional string or null`

        - `user_agent: optional string or null`

    - `id: optional string`

      Unique identifier for the activity e.g. 'activity_abcd1234'

    - `created_at: optional string`

      When this activity occurred.

      format: date-time

    - `organization_id: optional string or null`

      Organization ID this activity is associated with

    - `organization_uuid: optional string or null`

      Organization UUID where the activity occurred. Null when the activity is not tied to an organization (for example, login and logout events or calls to the Compliance API).

  - `InferenceHooksConfigUpdated object`

    Inference hooks configuration was created or updated for the organization.

    - `type: optional "inference_hooks_config_updated"`

      default: inference_hooks_config_updated

    - `actor: APIActor or UserActor or UnauthenticatedUserActor or 9 more`

      - `APIActor object`

        - `type: optional "api_actor"`

          default: api_actor

        - `api_key_id: string`

        - `ip_address: string`

        - `user_agent: string`

      - `UserActor object`

        - `type: optional "user_actor"`

          default: user_actor

        - `email_address: string`

          format: email

        - `ip_address: string`

        - `user_agent: string`

        - `user_id: string`

      - `UnauthenticatedUserActor object`

        - `type: optional "unauthenticated_user_actor"`

          default: unauthenticated_user_actor

        - `ip_address: string`

        - `user_agent: string`

        - `unauthenticated_email_address: optional string or null`

          format: email

      - `AnthropicActor object`

        - `type: optional "anthropic_actor"`

          default: anthropic_actor

        - `email_address: optional string or null`

          format: email

      - `SystemActor object`

        Automated background processing performed by Anthropic systems, acting
        without a user or customer credential.

        - `type: optional "system_actor"`

          default: system_actor

        - `service: optional string or null`

          Name of the automated process that performed the action, when known.

      - `AgentActor object`

        An agent acting under its own identity rather than a user's.

        - `type: optional "agent_actor"`

          default: agent_actor

        - `agent_id: string`

          The agent's ID, such as "cagt_01HX...".

      - `AdminAPIKeyActor object`

        - `type: optional "admin_api_key_actor"`

          default: admin_api_key_actor

        - `admin_api_key_id: string`

        - `ip_address: string`

        - `user_agent: string`

      - `ServiceAccountActor object`

        - `type: optional "service_account_actor"`

          default: service_account_actor

        - `ip_address: string`

        - `service_account_id: string`

        - `user_agent: string`

      - `ScimDirectorySyncActor object`

        - `type: optional "scim_directory_sync_actor"`

          default: scim_directory_sync_actor

        - `directory_id: string`

        - `workos_event_id: string`

        - `idp_connection_type: optional string or null`

      - `FederatedIdentityActor object`

        A federated external workload authenticated via a verified OIDC token.

        Carries the verified issuer, subject, and audience claims from the
        presented JWT.

        - `type: optional "federated_identity_actor"`

          default: federated_identity_actor

        - `issuer: string`

        - `subject: string`

        - `audience: optional array of string`

        - `ip_address: optional string or null`

        - `user_agent: optional string or null`

      - `FederatedActor object`

        An external identity asserted by a trusted provider — a cloud-provider
        gateway or a customer-registered federation issuer — acting without an
        Anthropic-provisioned account or service account.

        - `type: optional "federated_actor"`

          default: federated_actor

        - `provider: Aws or Azure or Gcp or Oidc`

          - `Aws object`

            Asserting party: the AWS account the organization is bound to.

            - `type: optional "aws"`

              default: aws

            - `account_id: string`

            - `signed_principal: string`

              The AWS-signed ARN of the IAM principal that requested the token.

          - `Azure object`

            Asserting party: the Azure subscription the organization is bound to.

            - `type: optional "azure"`

              default: azure

            - `subscription_id: string`

          - `Gcp object`

            Asserting party: the GCP project the organization is bound to.

            - `type: optional "gcp"`

              default: gcp

            - `project_number: string`

          - `Oidc object`

            Asserting party: a customer-registered OIDC federation issuer.

            - `type: optional "oidc"`

              default: oidc

            - `issuer: optional string or null`

              The federation issuer's URL. Null when the presented credential failed verification.

        - `ip_address: optional string or null`

        - `subject: optional string or null`

          The provider's verified identifier for the caller; its form depends on the provider.

        - `user_agent: optional string or null`

      - `AttestedDeviceActor object`

        An attested mobile device authenticated via Apple App Attest.

        - `type: optional "attested_device_actor"`

          default: attested_device_actor

        - `external_client_id: string`

        - `kid_hash: string`

        - `ip_address: optional string or null`

        - `user_agent: optional string or null`

    - `enabled: boolean`

      Whether Inference hooks enforcement is enabled after this change.

    - `enforcement_mode: string`

      Whether Inference hooks inspects both prompts and responses (prompt_and_response) or prompts only (prompt_only).

    - `fail_mode: string`

      Whether requests are allowed (fail_open) or blocked (fail_closed) when the Inference hooks endpoint cannot be reached.

    - `final_verdict_timeout_ms: number`

      Milliseconds inference waits for the Inference hooks verdict on the response.

    - `prompt_verdict_timeout_ms: number`

      Milliseconds inference waits for the Inference hooks verdict on the prompt.

    - `webhook_url: string`

      Scheme and host of the endpoint that Inference hooks sends prompts, responses and files or their details to after this change, for example `https://hooks.example.com`; the port, path and query are never included. Empty when the address cannot be shown safely, and on activities recorded before this field was limited to scheme and host.

    - `id: optional string`

      Unique identifier for the activity e.g. 'activity_abcd1234'

    - `allow_files_over_limit: optional boolean or null`

      Whether a file over the size limit is accepted with no file validation, as configured after this change. On a save of these settings, null or absent when the save left the setting out and it is not available to the organization. On the record written when the organization's Inference hooks setting was turned on, which sets enabled to false: null or absent unless file validation was on.

    - `created_at: optional string`

      When this activity occurred.

      format: date-time

    - `deny_message: optional string or null`

      Administrator-written text shown to users at the end of the error message when a request is blocked by the organization's Inference hooks policy, as configured after this change. Null when the built-in default message is in effect; an empty string when the administrator configured an empty message, in which case no text is appended.

    - `deny_message_enabled: optional boolean or null`

      Whether the organization has the appended deny message turned on, as configured after this change. When on, the administrator-written message (or the built-in default, when none is configured) is appended to the error users see when a request is blocked by the organization's Inference hooks policy; no text is appended when the administrator-written message is empty, or when this is off.

    - `extra_header_names: optional array of string or null`

      Names of the custom HTTP headers attached to every Inference hooks request after this change, or null when this update did not change headers. Header values are write-only and are not recorded.

    - `file_upload_max_bytes: optional number or null`

      Size limit of file validation, in bytes, as configured after this change. On a save of these settings, null or absent when the save left the setting out and it is not available to the organization. On the record written when the organization's Inference hooks setting was turned on, which sets enabled to false: null or absent unless file validation was on.

    - `file_upload_verdict_timeout_ms: optional number or null`

      Milliseconds a file upload waits for the Inference hooks verdict, as configured after this change. On a save of these settings, null or absent when the save left the setting out and it is not available to the organization. On the record written when the organization's Inference hooks setting was turned on, which sets enabled to false: null or absent unless file validation was on.

    - `organization_id: optional string or null`

      Organization ID this activity is associated with

    - `organization_uuid: optional string or null`

      Organization UUID where the activity occurred. Null when the activity is not tied to an organization (for example, login and logout events or calls to the Compliance API).

    - `rbac_inclusion_enabled: optional boolean or null`

      Whether Inference hooks apply only to members whose role grants the Inference hooks inspection permission, as configured after this change. Null means the setting is off: either nothing has been saved for it, or it is not available to the organization. When on, requests from members whose roles do not grant that permission are not sent to the organization's endpoint. Only a custom role that this permission was added to grants it; setting a role's "Capability access" to "All capabilities" or "All generally available" does not grant it. Members on one of the organization's built-in roles (such as User, Admin, or Owner) rather than a custom role never have this permission. Requests not tied to a member, such as those made with an API key, are not sent either, and neither are requests from Claude in Slack conversations.

    - `reset_circuit_breaker: optional boolean or null`

      Whether this update carried an explicit request to clear the circuit breaker. A tripped breaker otherwise survives configuration updates; it also clears whenever an update enables enforcement.

    - `rollout_percentage: optional number or null`

      Percentage of requests and uploads (0-100) inspected by Inference hooks after this change, or null when this update did not change it. 0 disables inspection.

    - `send_file_content: optional boolean or null`

      Whether the organization's endpoint gets file content as well as metadata, as configured after this change. On a save of these settings, null or absent when the save left the setting out and it is not available to the organization. On the record written when the organization's Inference hooks setting was turned on, which sets enabled to false: null or absent unless file validation was on.

    - `shadow_mode: optional boolean or null`

      Whether the organization's Inference hooks run in shadow mode after this change, or null when this update did not change it. In shadow mode, prompts and files or their details are still sent to the organization's endpoint, but no verdict blocks a request or an upload.

    - `validate_file_uploads: optional boolean or null`

      Whether Inference hooks validate file uploads, as configured after this change. On a save of these settings, null or absent when the save left the setting out and it is not available to the organization. On the record written when the organization's Inference hooks setting was turned on, which sets enabled to false: null or absent unless file validation was on.

    - `validate_prompts: optional boolean or null`

      Whether Inference hooks validate prompts and tool calls, as configured after this change. When off, prompts and tool calls are not sent to the organization's endpoint. On a save of these settings, null or absent when all of these hold: the save left the setting out, prompt validation is on, and the setting is not available to the organization. On the record written when the organization's Inference hooks setting was turned on, which sets enabled to false: null or absent unless prompt validation was off or file validation was on.

    - `validate_tool_calls: optional boolean or null`

      Whether Inference hooks validate tool calls, as configured after this change. Null means tool calls are not validated: either nothing has been saved for this setting, as in a configuration created before the setting became available, or the setting is not yet available to the organization. A configuration created once the setting is available starts with it on by default. When on, tool calls the model requests are also sent to the organization's endpoint before they run, and its verdict is applied as it is for prompts.

    - `webhook_url_changed: optional boolean or null`

      Whether this update changed the endpoint address, including a port, path or query that webhook_url does not show. Null or absent on the record written when the organization's Inference hooks setting was turned on, which sets enabled to false and changes no address, and on activities recorded before this field was set on every save.

  - `InferenceHooksSigningSecretGenerated object`

    A request signing secret was generated for the organization's Inference hooks configuration.

    - `type: optional "inference_hooks_signing_secret_generated"`

      default: inference_hooks_signing_secret_generated

    - `actor: APIActor or UserActor or UnauthenticatedUserActor or 9 more`

      - `APIActor object`

        - `type: optional "api_actor"`

          default: api_actor

        - `api_key_id: string`

        - `ip_address: string`

        - `user_agent: string`

      - `UserActor object`

        - `type: optional "user_actor"`

          default: user_actor

        - `email_address: string`

          format: email

        - `ip_address: string`

        - `user_agent: string`

        - `user_id: string`

      - `UnauthenticatedUserActor object`

        - `type: optional "unauthenticated_user_actor"`

          default: unauthenticated_user_actor

        - `ip_address: string`

        - `user_agent: string`

        - `unauthenticated_email_address: optional string or null`

          format: email

      - `AnthropicActor object`

        - `type: optional "anthropic_actor"`

          default: anthropic_actor

        - `email_address: optional string or null`

          format: email

      - `SystemActor object`

        Automated background processing performed by Anthropic systems, acting
        without a user or customer credential.

        - `type: optional "system_actor"`

          default: system_actor

        - `service: optional string or null`

          Name of the automated process that performed the action, when known.

      - `AgentActor object`

        An agent acting under its own identity rather than a user's.

        - `type: optional "agent_actor"`

          default: agent_actor

        - `agent_id: string`

          The agent's ID, such as "cagt_01HX...".

      - `AdminAPIKeyActor object`

        - `type: optional "admin_api_key_actor"`

          default: admin_api_key_actor

        - `admin_api_key_id: string`

        - `ip_address: string`

        - `user_agent: string`

      - `ServiceAccountActor object`

        - `type: optional "service_account_actor"`

          default: service_account_actor

        - `ip_address: string`

        - `service_account_id: string`

        - `user_agent: string`

      - `ScimDirectorySyncActor object`

        - `type: optional "scim_directory_sync_actor"`

          default: scim_directory_sync_actor

        - `directory_id: string`

        - `workos_event_id: string`

        - `idp_connection_type: optional string or null`

      - `FederatedIdentityActor object`

        A federated external workload authenticated via a verified OIDC token.

        Carries the verified issuer, subject, and audience claims from the
        presented JWT.

        - `type: optional "federated_identity_actor"`

          default: federated_identity_actor

        - `issuer: string`

        - `subject: string`

        - `audience: optional array of string`

        - `ip_address: optional string or null`

        - `user_agent: optional string or null`

      - `FederatedActor object`

        An external identity asserted by a trusted provider — a cloud-provider
        gateway or a customer-registered federation issuer — acting without an
        Anthropic-provisioned account or service account.

        - `type: optional "federated_actor"`

          default: federated_actor

        - `provider: Aws or Azure or Gcp or Oidc`

          - `Aws object`

            Asserting party: the AWS account the organization is bound to.

            - `type: optional "aws"`

              default: aws

            - `account_id: string`

            - `signed_principal: string`

              The AWS-signed ARN of the IAM principal that requested the token.

          - `Azure object`

            Asserting party: the Azure subscription the organization is bound to.

            - `type: optional "azure"`

              default: azure

            - `subscription_id: string`

          - `Gcp object`

            Asserting party: the GCP project the organization is bound to.

            - `type: optional "gcp"`

              default: gcp

            - `project_number: string`

          - `Oidc object`

            Asserting party: a customer-registered OIDC federation issuer.

            - `type: optional "oidc"`

              default: oidc

            - `issuer: optional string or null`

              The federation issuer's URL. Null when the presented credential failed verification.

        - `ip_address: optional string or null`

        - `subject: optional string or null`

          The provider's verified identifier for the caller; its form depends on the provider.

        - `user_agent: optional string or null`

      - `AttestedDeviceActor object`

        An attested mobile device authenticated via Apple App Attest.

        - `type: optional "attested_device_actor"`

          default: attested_device_actor

        - `external_client_id: string`

        - `kid_hash: string`

        - `ip_address: optional string or null`

        - `user_agent: optional string or null`

    - `rotated: boolean`

      Whether this generation replaced an existing signing secret (true) or created the organization's first one (false). Replacing a secret invalidates the previous one immediately.

    - `id: optional string`

      Unique identifier for the activity e.g. 'activity_abcd1234'

    - `created_at: optional string`

      When this activity occurred.

      format: date-time

    - `organization_id: optional string or null`

      Organization ID this activity is associated with

    - `organization_uuid: optional string or null`

      Organization UUID where the activity occurred. Null when the activity is not tied to an organization (for example, login and logout events or calls to the Compliance API).

  - `DomainClaimCancelled object`

    A pending domain claim was cancelled before it took effect, so the personal accounts on the claimed domains will no longer be migrated or deactivated at its deadline.

    - `type: optional "domain_claim_cancelled"`

      default: domain_claim_cancelled

    - `actor: APIActor or UserActor or UnauthenticatedUserActor or 9 more`

      - `APIActor object`

        - `type: optional "api_actor"`

          default: api_actor

        - `api_key_id: string`

        - `ip_address: string`

        - `user_agent: string`

      - `UserActor object`

        - `type: optional "user_actor"`

          default: user_actor

        - `email_address: string`

          format: email

        - `ip_address: string`

        - `user_agent: string`

        - `user_id: string`

      - `UnauthenticatedUserActor object`

        - `type: optional "unauthenticated_user_actor"`

          default: unauthenticated_user_actor

        - `ip_address: string`

        - `user_agent: string`

        - `unauthenticated_email_address: optional string or null`

          format: email

      - `AnthropicActor object`

        - `type: optional "anthropic_actor"`

          default: anthropic_actor

        - `email_address: optional string or null`

          format: email

      - `SystemActor object`

        Automated background processing performed by Anthropic systems, acting
        without a user or customer credential.

        - `type: optional "system_actor"`

          default: system_actor

        - `service: optional string or null`

          Name of the automated process that performed the action, when known.

      - `AgentActor object`

        An agent acting under its own identity rather than a user's.

        - `type: optional "agent_actor"`

          default: agent_actor

        - `agent_id: string`

          The agent's ID, such as "cagt_01HX...".

      - `AdminAPIKeyActor object`

        - `type: optional "admin_api_key_actor"`

          default: admin_api_key_actor

        - `admin_api_key_id: string`

        - `ip_address: string`

        - `user_agent: string`

      - `ServiceAccountActor object`

        - `type: optional "service_account_actor"`

          default: service_account_actor

        - `ip_address: string`

        - `service_account_id: string`

        - `user_agent: string`

      - `ScimDirectorySyncActor object`

        - `type: optional "scim_directory_sync_actor"`

          default: scim_directory_sync_actor

        - `directory_id: string`

        - `workos_event_id: string`

        - `idp_connection_type: optional string or null`

      - `FederatedIdentityActor object`

        A federated external workload authenticated via a verified OIDC token.

        Carries the verified issuer, subject, and audience claims from the
        presented JWT.

        - `type: optional "federated_identity_actor"`

          default: federated_identity_actor

        - `issuer: string`

        - `subject: string`

        - `audience: optional array of string`

        - `ip_address: optional string or null`

        - `user_agent: optional string or null`

      - `FederatedActor object`

        An external identity asserted by a trusted provider — a cloud-provider
        gateway or a customer-registered federation issuer — acting without an
        Anthropic-provisioned account or service account.

        - `type: optional "federated_actor"`

          default: federated_actor

        - `provider: Aws or Azure or Gcp or Oidc`

          - `Aws object`

            Asserting party: the AWS account the organization is bound to.

            - `type: optional "aws"`

              default: aws

            - `account_id: string`

            - `signed_principal: string`

              The AWS-signed ARN of the IAM principal that requested the token.

          - `Azure object`

            Asserting party: the Azure subscription the organization is bound to.

            - `type: optional "azure"`

              default: azure

            - `subscription_id: string`

          - `Gcp object`

            Asserting party: the GCP project the organization is bound to.

            - `type: optional "gcp"`

              default: gcp

            - `project_number: string`

          - `Oidc object`

            Asserting party: a customer-registered OIDC federation issuer.

            - `type: optional "oidc"`

              default: oidc

            - `issuer: optional string or null`

              The federation issuer's URL. Null when the presented credential failed verification.

        - `ip_address: optional string or null`

        - `subject: optional string or null`

          The provider's verified identifier for the caller; its form depends on the provider.

        - `user_agent: optional string or null`

      - `AttestedDeviceActor object`

        An attested mobile device authenticated via Apple App Attest.

        - `type: optional "attested_device_actor"`

          default: attested_device_actor

        - `external_client_id: string`

        - `kid_hash: string`

        - `ip_address: optional string or null`

        - `user_agent: optional string or null`

    - `domain_claim_id: string`

      The domain claim that was cancelled, e.g. "dclm_01Ab...".

    - `id: optional string`

      Unique identifier for the activity e.g. 'activity_abcd1234'

    - `created_at: optional string`

      When this activity occurred.

      format: date-time

    - `organization_id: optional string or null`

      Organization ID this activity is associated with

    - `organization_uuid: optional string or null`

      Organization UUID where the activity occurred. Null when the activity is not tied to an organization (for example, login and logout events or calls to the Compliance API).

  - `DomainClaimDeadlineUpdated object`

    The migration deadline of a pending domain claim was moved to a later or an earlier date by Anthropic staff or an automated process.

    - `type: optional "domain_claim_deadline_updated"`

      default: domain_claim_deadline_updated

    - `action: "extended" or "shortened" or "unspecified"`

      Whether the deadline was extended (moved later) or shortened (moved earlier).

      - `"extended"`

      - `"shortened"`

      - `"unspecified"`

    - `actor: APIActor or UserActor or UnauthenticatedUserActor or 9 more`

      - `APIActor object`

        - `type: optional "api_actor"`

          default: api_actor

        - `api_key_id: string`

        - `ip_address: string`

        - `user_agent: string`

      - `UserActor object`

        - `type: optional "user_actor"`

          default: user_actor

        - `email_address: string`

          format: email

        - `ip_address: string`

        - `user_agent: string`

        - `user_id: string`

      - `UnauthenticatedUserActor object`

        - `type: optional "unauthenticated_user_actor"`

          default: unauthenticated_user_actor

        - `ip_address: string`

        - `user_agent: string`

        - `unauthenticated_email_address: optional string or null`

          format: email

      - `AnthropicActor object`

        - `type: optional "anthropic_actor"`

          default: anthropic_actor

        - `email_address: optional string or null`

          format: email

      - `SystemActor object`

        Automated background processing performed by Anthropic systems, acting
        without a user or customer credential.

        - `type: optional "system_actor"`

          default: system_actor

        - `service: optional string or null`

          Name of the automated process that performed the action, when known.

      - `AgentActor object`

        An agent acting under its own identity rather than a user's.

        - `type: optional "agent_actor"`

          default: agent_actor

        - `agent_id: string`

          The agent's ID, such as "cagt_01HX...".

      - `AdminAPIKeyActor object`

        - `type: optional "admin_api_key_actor"`

          default: admin_api_key_actor

        - `admin_api_key_id: string`

        - `ip_address: string`

        - `user_agent: string`

      - `ServiceAccountActor object`

        - `type: optional "service_account_actor"`

          default: service_account_actor

        - `ip_address: string`

        - `service_account_id: string`

        - `user_agent: string`

      - `ScimDirectorySyncActor object`

        - `type: optional "scim_directory_sync_actor"`

          default: scim_directory_sync_actor

        - `directory_id: string`

        - `workos_event_id: string`

        - `idp_connection_type: optional string or null`

      - `FederatedIdentityActor object`

        A federated external workload authenticated via a verified OIDC token.

        Carries the verified issuer, subject, and audience claims from the
        presented JWT.

        - `type: optional "federated_identity_actor"`

          default: federated_identity_actor

        - `issuer: string`

        - `subject: string`

        - `audience: optional array of string`

        - `ip_address: optional string or null`

        - `user_agent: optional string or null`

      - `FederatedActor object`

        An external identity asserted by a trusted provider — a cloud-provider
        gateway or a customer-registered federation issuer — acting without an
        Anthropic-provisioned account or service account.

        - `type: optional "federated_actor"`

          default: federated_actor

        - `provider: Aws or Azure or Gcp or Oidc`

          - `Aws object`

            Asserting party: the AWS account the organization is bound to.

            - `type: optional "aws"`

              default: aws

            - `account_id: string`

            - `signed_principal: string`

              The AWS-signed ARN of the IAM principal that requested the token.

          - `Azure object`

            Asserting party: the Azure subscription the organization is bound to.

            - `type: optional "azure"`

              default: azure

            - `subscription_id: string`

          - `Gcp object`

            Asserting party: the GCP project the organization is bound to.

            - `type: optional "gcp"`

              default: gcp

            - `project_number: string`

          - `Oidc object`

            Asserting party: a customer-registered OIDC federation issuer.

            - `type: optional "oidc"`

              default: oidc

            - `issuer: optional string or null`

              The federation issuer's URL. Null when the presented credential failed verification.

        - `ip_address: optional string or null`

        - `subject: optional string or null`

          The provider's verified identifier for the caller; its form depends on the provider.

        - `user_agent: optional string or null`

      - `AttestedDeviceActor object`

        An attested mobile device authenticated via Apple App Attest.

        - `type: optional "attested_device_actor"`

          default: attested_device_actor

        - `external_client_id: string`

        - `kid_hash: string`

        - `ip_address: optional string or null`

        - `user_agent: optional string or null`

    - `domain_claim_id: string`

      The domain claim whose deadline was moved, e.g. "dclm_01Ab...".

    - `id: optional string`

      Unique identifier for the activity e.g. 'activity_abcd1234'

    - `created_at: optional string`

      When this activity occurred.

      format: date-time

    - `deadline_at: optional string or null`

      The deadline after the change.

      format: date-time

    - `organization_id: optional string or null`

      Organization ID this activity is associated with

    - `organization_uuid: optional string or null`

      Organization UUID where the activity occurred. Null when the activity is not tied to an organization (for example, login and logout events or calls to the Compliance API).

    - `previous_deadline_at: optional string or null`

      The deadline before the change.

      format: date-time

  - `DomainClaimInitiated object`

    Domain capture claim initiated over personal accounts on verified domains.

    - `type: optional "domain_claim_initiated"`

      default: domain_claim_initiated

    - `actor: APIActor or UserActor or UnauthenticatedUserActor or 9 more`

      - `APIActor object`

        - `type: optional "api_actor"`

          default: api_actor

        - `api_key_id: string`

        - `ip_address: string`

        - `user_agent: string`

      - `UserActor object`

        - `type: optional "user_actor"`

          default: user_actor

        - `email_address: string`

          format: email

        - `ip_address: string`

        - `user_agent: string`

        - `user_id: string`

      - `UnauthenticatedUserActor object`

        - `type: optional "unauthenticated_user_actor"`

          default: unauthenticated_user_actor

        - `ip_address: string`

        - `user_agent: string`

        - `unauthenticated_email_address: optional string or null`

          format: email

      - `AnthropicActor object`

        - `type: optional "anthropic_actor"`

          default: anthropic_actor

        - `email_address: optional string or null`

          format: email

      - `SystemActor object`

        Automated background processing performed by Anthropic systems, acting
        without a user or customer credential.

        - `type: optional "system_actor"`

          default: system_actor

        - `service: optional string or null`

          Name of the automated process that performed the action, when known.

      - `AgentActor object`

        An agent acting under its own identity rather than a user's.

        - `type: optional "agent_actor"`

          default: agent_actor

        - `agent_id: string`

          The agent's ID, such as "cagt_01HX...".

      - `AdminAPIKeyActor object`

        - `type: optional "admin_api_key_actor"`

          default: admin_api_key_actor

        - `admin_api_key_id: string`

        - `ip_address: string`

        - `user_agent: string`

      - `ServiceAccountActor object`

        - `type: optional "service_account_actor"`

          default: service_account_actor

        - `ip_address: string`

        - `service_account_id: string`

        - `user_agent: string`

      - `ScimDirectorySyncActor object`

        - `type: optional "scim_directory_sync_actor"`

          default: scim_directory_sync_actor

        - `directory_id: string`

        - `workos_event_id: string`

        - `idp_connection_type: optional string or null`

      - `FederatedIdentityActor object`

        A federated external workload authenticated via a verified OIDC token.

        Carries the verified issuer, subject, and audience claims from the
        presented JWT.

        - `type: optional "federated_identity_actor"`

          default: federated_identity_actor

        - `issuer: string`

        - `subject: string`

        - `audience: optional array of string`

        - `ip_address: optional string or null`

        - `user_agent: optional string or null`

      - `FederatedActor object`

        An external identity asserted by a trusted provider — a cloud-provider
        gateway or a customer-registered federation issuer — acting without an
        Anthropic-provisioned account or service account.

        - `type: optional "federated_actor"`

          default: federated_actor

        - `provider: Aws or Azure or Gcp or Oidc`

          - `Aws object`

            Asserting party: the AWS account the organization is bound to.

            - `type: optional "aws"`

              default: aws

            - `account_id: string`

            - `signed_principal: string`

              The AWS-signed ARN of the IAM principal that requested the token.

          - `Azure object`

            Asserting party: the Azure subscription the organization is bound to.

            - `type: optional "azure"`

              default: azure

            - `subscription_id: string`

          - `Gcp object`

            Asserting party: the GCP project the organization is bound to.

            - `type: optional "gcp"`

              default: gcp

            - `project_number: string`

          - `Oidc object`

            Asserting party: a customer-registered OIDC federation issuer.

            - `type: optional "oidc"`

              default: oidc

            - `issuer: optional string or null`

              The federation issuer's URL. Null when the presented credential failed verification.

        - `ip_address: optional string or null`

        - `subject: optional string or null`

          The provider's verified identifier for the caller; its form depends on the provider.

        - `user_agent: optional string or null`

      - `AttestedDeviceActor object`

        An attested mobile device authenticated via Apple App Attest.

        - `type: optional "attested_device_actor"`

          default: attested_device_actor

        - `external_client_id: string`

        - `kid_hash: string`

        - `ip_address: optional string or null`

        - `user_agent: optional string or null`

    - `id: optional string`

      Unique identifier for the activity e.g. 'activity_abcd1234'

    - `created_at: optional string`

      When this activity occurred.

      format: date-time

    - `organization_id: optional string or null`

      Organization ID this activity is associated with

    - `organization_uuid: optional string or null`

      Organization UUID where the activity occurred. Null when the activity is not tied to an organization (for example, login and logout events or calls to the Compliance API).

  - `EndUserInviteRequested object`

    Non-admin member submitted an invite request for a new org member.

    - `type: optional "end_user_invite_requested"`

      default: end_user_invite_requested

    - `actor: APIActor or UserActor or UnauthenticatedUserActor or 9 more`

      - `APIActor object`

        - `type: optional "api_actor"`

          default: api_actor

        - `api_key_id: string`

        - `ip_address: string`

        - `user_agent: string`

      - `UserActor object`

        - `type: optional "user_actor"`

          default: user_actor

        - `email_address: string`

          format: email

        - `ip_address: string`

        - `user_agent: string`

        - `user_id: string`

      - `UnauthenticatedUserActor object`

        - `type: optional "unauthenticated_user_actor"`

          default: unauthenticated_user_actor

        - `ip_address: string`

        - `user_agent: string`

        - `unauthenticated_email_address: optional string or null`

          format: email

      - `AnthropicActor object`

        - `type: optional "anthropic_actor"`

          default: anthropic_actor

        - `email_address: optional string or null`

          format: email

      - `SystemActor object`

        Automated background processing performed by Anthropic systems, acting
        without a user or customer credential.

        - `type: optional "system_actor"`

          default: system_actor

        - `service: optional string or null`

          Name of the automated process that performed the action, when known.

      - `AgentActor object`

        An agent acting under its own identity rather than a user's.

        - `type: optional "agent_actor"`

          default: agent_actor

        - `agent_id: string`

          The agent's ID, such as "cagt_01HX...".

      - `AdminAPIKeyActor object`

        - `type: optional "admin_api_key_actor"`

          default: admin_api_key_actor

        - `admin_api_key_id: string`

        - `ip_address: string`

        - `user_agent: string`

      - `ServiceAccountActor object`

        - `type: optional "service_account_actor"`

          default: service_account_actor

        - `ip_address: string`

        - `service_account_id: string`

        - `user_agent: string`

      - `ScimDirectorySyncActor object`

        - `type: optional "scim_directory_sync_actor"`

          default: scim_directory_sync_actor

        - `directory_id: string`

        - `workos_event_id: string`

        - `idp_connection_type: optional string or null`

      - `FederatedIdentityActor object`

        A federated external workload authenticated via a verified OIDC token.

        Carries the verified issuer, subject, and audience claims from the
        presented JWT.

        - `type: optional "federated_identity_actor"`

          default: federated_identity_actor

        - `issuer: string`

        - `subject: string`

        - `audience: optional array of string`

        - `ip_address: optional string or null`

        - `user_agent: optional string or null`

      - `FederatedActor object`

        An external identity asserted by a trusted provider — a cloud-provider
        gateway or a customer-registered federation issuer — acting without an
        Anthropic-provisioned account or service account.

        - `type: optional "federated_actor"`

          default: federated_actor

        - `provider: Aws or Azure or Gcp or Oidc`

          - `Aws object`

            Asserting party: the AWS account the organization is bound to.

            - `type: optional "aws"`

              default: aws

            - `account_id: string`

            - `signed_principal: string`

              The AWS-signed ARN of the IAM principal that requested the token.

          - `Azure object`

            Asserting party: the Azure subscription the organization is bound to.

            - `type: optional "azure"`

              default: azure

            - `subscription_id: string`

          - `Gcp object`

            Asserting party: the GCP project the organization is bound to.

            - `type: optional "gcp"`

              default: gcp

            - `project_number: string`

          - `Oidc object`

            Asserting party: a customer-registered OIDC federation issuer.

            - `type: optional "oidc"`

              default: oidc

            - `issuer: optional string or null`

              The federation issuer's URL. Null when the presented credential failed verification.

        - `ip_address: optional string or null`

        - `subject: optional string or null`

          The provider's verified identifier for the caller; its form depends on the provider.

        - `user_agent: optional string or null`

      - `AttestedDeviceActor object`

        An attested mobile device authenticated via Apple App Attest.

        - `type: optional "attested_device_actor"`

          default: attested_device_actor

        - `external_client_id: string`

        - `kid_hash: string`

        - `ip_address: optional string or null`

        - `user_agent: optional string or null`

    - `invitee_email: string`

    - `id: optional string`

      Unique identifier for the activity e.g. 'activity_abcd1234'

    - `created_at: optional string`

      When this activity occurred.

      format: date-time

    - `organization_id: optional string or null`

      Organization ID this activity is associated with

    - `organization_uuid: optional string or null`

      Organization UUID where the activity occurred. Null when the activity is not tied to an organization (for example, login and logout events or calls to the Compliance API).

  - `EnvironmentArchived object`

    An environment was archived.

    - `type: optional "environment_archived"`

      default: environment_archived

    - `actor: APIActor or UserActor or UnauthenticatedUserActor or 9 more`

      - `APIActor object`

        - `type: optional "api_actor"`

          default: api_actor

        - `api_key_id: string`

        - `ip_address: string`

        - `user_agent: string`

      - `UserActor object`

        - `type: optional "user_actor"`

          default: user_actor

        - `email_address: string`

          format: email

        - `ip_address: string`

        - `user_agent: string`

        - `user_id: string`

      - `UnauthenticatedUserActor object`

        - `type: optional "unauthenticated_user_actor"`

          default: unauthenticated_user_actor

        - `ip_address: string`

        - `user_agent: string`

        - `unauthenticated_email_address: optional string or null`

          format: email

      - `AnthropicActor object`

        - `type: optional "anthropic_actor"`

          default: anthropic_actor

        - `email_address: optional string or null`

          format: email

      - `SystemActor object`

        Automated background processing performed by Anthropic systems, acting
        without a user or customer credential.

        - `type: optional "system_actor"`

          default: system_actor

        - `service: optional string or null`

          Name of the automated process that performed the action, when known.

      - `AgentActor object`

        An agent acting under its own identity rather than a user's.

        - `type: optional "agent_actor"`

          default: agent_actor

        - `agent_id: string`

          The agent's ID, such as "cagt_01HX...".

      - `AdminAPIKeyActor object`

        - `type: optional "admin_api_key_actor"`

          default: admin_api_key_actor

        - `admin_api_key_id: string`

        - `ip_address: string`

        - `user_agent: string`

      - `ServiceAccountActor object`

        - `type: optional "service_account_actor"`

          default: service_account_actor

        - `ip_address: string`

        - `service_account_id: string`

        - `user_agent: string`

      - `ScimDirectorySyncActor object`

        - `type: optional "scim_directory_sync_actor"`

          default: scim_directory_sync_actor

        - `directory_id: string`

        - `workos_event_id: string`

        - `idp_connection_type: optional string or null`

      - `FederatedIdentityActor object`

        A federated external workload authenticated via a verified OIDC token.

        Carries the verified issuer, subject, and audience claims from the
        presented JWT.

        - `type: optional "federated_identity_actor"`

          default: federated_identity_actor

        - `issuer: string`

        - `subject: string`

        - `audience: optional array of string`

        - `ip_address: optional string or null`

        - `user_agent: optional string or null`

      - `FederatedActor object`

        An external identity asserted by a trusted provider — a cloud-provider
        gateway or a customer-registered federation issuer — acting without an
        Anthropic-provisioned account or service account.

        - `type: optional "federated_actor"`

          default: federated_actor

        - `provider: Aws or Azure or Gcp or Oidc`

          - `Aws object`

            Asserting party: the AWS account the organization is bound to.

            - `type: optional "aws"`

              default: aws

            - `account_id: string`

            - `signed_principal: string`

              The AWS-signed ARN of the IAM principal that requested the token.

          - `Azure object`

            Asserting party: the Azure subscription the organization is bound to.

            - `type: optional "azure"`

              default: azure

            - `subscription_id: string`

          - `Gcp object`

            Asserting party: the GCP project the organization is bound to.

            - `type: optional "gcp"`

              default: gcp

            - `project_number: string`

          - `Oidc object`

            Asserting party: a customer-registered OIDC federation issuer.

            - `type: optional "oidc"`

              default: oidc

            - `issuer: optional string or null`

              The federation issuer's URL. Null when the presented credential failed verification.

        - `ip_address: optional string or null`

        - `subject: optional string or null`

          The provider's verified identifier for the caller; its form depends on the provider.

        - `user_agent: optional string or null`

      - `AttestedDeviceActor object`

        An attested mobile device authenticated via Apple App Attest.

        - `type: optional "attested_device_actor"`

          default: attested_device_actor

        - `external_client_id: string`

        - `kid_hash: string`

        - `ip_address: optional string or null`

        - `user_agent: optional string or null`

    - `environment_id: string`

      Tagged ID of the archived environment

    - `id: optional string`

      Unique identifier for the activity e.g. 'activity_abcd1234'

    - `created_at: optional string`

      When this activity occurred.

      format: date-time

    - `organization_id: optional string or null`

      Organization ID this activity is associated with

    - `organization_uuid: optional string or null`

      Organization UUID where the activity occurred. Null when the activity is not tied to an organization (for example, login and logout events or calls to the Compliance API).

  - `EnvironmentCreated object`

    An environment was created.

    - `type: optional "environment_created"`

      default: environment_created

    - `actor: APIActor or UserActor or UnauthenticatedUserActor or 9 more`

      - `APIActor object`

        - `type: optional "api_actor"`

          default: api_actor

        - `api_key_id: string`

        - `ip_address: string`

        - `user_agent: string`

      - `UserActor object`

        - `type: optional "user_actor"`

          default: user_actor

        - `email_address: string`

          format: email

        - `ip_address: string`

        - `user_agent: string`

        - `user_id: string`

      - `UnauthenticatedUserActor object`

        - `type: optional "unauthenticated_user_actor"`

          default: unauthenticated_user_actor

        - `ip_address: string`

        - `user_agent: string`

        - `unauthenticated_email_address: optional string or null`

          format: email

      - `AnthropicActor object`

        - `type: optional "anthropic_actor"`

          default: anthropic_actor

        - `email_address: optional string or null`

          format: email

      - `SystemActor object`

        Automated background processing performed by Anthropic systems, acting
        without a user or customer credential.

        - `type: optional "system_actor"`

          default: system_actor

        - `service: optional string or null`

          Name of the automated process that performed the action, when known.

      - `AgentActor object`

        An agent acting under its own identity rather than a user's.

        - `type: optional "agent_actor"`

          default: agent_actor

        - `agent_id: string`

          The agent's ID, such as "cagt_01HX...".

      - `AdminAPIKeyActor object`

        - `type: optional "admin_api_key_actor"`

          default: admin_api_key_actor

        - `admin_api_key_id: string`

        - `ip_address: string`

        - `user_agent: string`

      - `ServiceAccountActor object`

        - `type: optional "service_account_actor"`

          default: service_account_actor

        - `ip_address: string`

        - `service_account_id: string`

        - `user_agent: string`

      - `ScimDirectorySyncActor object`

        - `type: optional "scim_directory_sync_actor"`

          default: scim_directory_sync_actor

        - `directory_id: string`

        - `workos_event_id: string`

        - `idp_connection_type: optional string or null`

      - `FederatedIdentityActor object`

        A federated external workload authenticated via a verified OIDC token.

        Carries the verified issuer, subject, and audience claims from the
        presented JWT.

        - `type: optional "federated_identity_actor"`

          default: federated_identity_actor

        - `issuer: string`

        - `subject: string`

        - `audience: optional array of string`

        - `ip_address: optional string or null`

        - `user_agent: optional string or null`

      - `FederatedActor object`

        An external identity asserted by a trusted provider — a cloud-provider
        gateway or a customer-registered federation issuer — acting without an
        Anthropic-provisioned account or service account.

        - `type: optional "federated_actor"`

          default: federated_actor

        - `provider: Aws or Azure or Gcp or Oidc`

          - `Aws object`

            Asserting party: the AWS account the organization is bound to.

            - `type: optional "aws"`

              default: aws

            - `account_id: string`

            - `signed_principal: string`

              The AWS-signed ARN of the IAM principal that requested the token.

          - `Azure object`

            Asserting party: the Azure subscription the organization is bound to.

            - `type: optional "azure"`

              default: azure

            - `subscription_id: string`

          - `Gcp object`

            Asserting party: the GCP project the organization is bound to.

            - `type: optional "gcp"`

              default: gcp

            - `project_number: string`

          - `Oidc object`

            Asserting party: a customer-registered OIDC federation issuer.

            - `type: optional "oidc"`

              default: oidc

            - `issuer: optional string or null`

              The federation issuer's URL. Null when the presented credential failed verification.

        - `ip_address: optional string or null`

        - `subject: optional string or null`

          The provider's verified identifier for the caller; its form depends on the provider.

        - `user_agent: optional string or null`

      - `AttestedDeviceActor object`

        An attested mobile device authenticated via Apple App Attest.

        - `type: optional "attested_device_actor"`

          default: attested_device_actor

        - `external_client_id: string`

        - `kid_hash: string`

        - `ip_address: optional string or null`

        - `user_agent: optional string or null`

    - `config: AnthropicCloud or Byoc or Bridge`

      Summary of the configuration the environment was created with

      - `AnthropicCloud object`

        An environment hosted by Anthropic (type `cloud` in the Claude API, a cloud environment in Claude Code): its networking mode, the size of its host allowlist, the size and SHA-256 digest of its init script, and how many environment variables and packages it sets.

        - `type: optional "anthropic_cloud"`

          default: anthropic_cloud

        - `networking_type: "custom_only" or "limited" or "package_managers_and_custom" or 2 more`

          Networking mode. Older records may say `package_managers_and_custom` or `custom_only`, earlier forms of `limited`.

          - `"custom_only"`

          - `"limited"`

          - `"package_managers_and_custom"`

          - `"unrestricted"`

          - `"unspecified"`

        - `init_script_sha256: optional string or null`

          SHA-256 digest (lowercase hex) of the init script's UTF-8 bytes; the digest of the empty string when no script is set. Lets an auditor match the event to the live script; the script itself is never recorded. May be absent on activities recorded before this field was introduced.

        - `init_script_size_bytes: optional number or null`

          Size of the init script (the setup script in Claude Code) in bytes; 0 when no script is set. May be absent on activities recorded before this field was introduced.

        - `num_allowed_hosts: optional number or null`

          Number of hosts on the environment's allowlist; unset when the networking mode carries no allowlist.

        - `num_environment_variables: optional number or null`

          Number of environment variables set. Variable names and values are never recorded. May be absent on activities recorded before this field was introduced.

        - `num_packages: optional number or null`

          Number of distinct package specs to install, counted across every package manager. Package specs are never recorded. May be absent on activities recorded before this field was introduced.

      - `Byoc object`

        A self-hosted environment, run on the customer's own infrastructure (type `self_hosted` in the Claude API).

        - `type: optional "byoc"`

          default: byoc

      - `Bridge object`

        An environment that represents a machine the customer runs, such as a laptop.

        - `type: optional "bridge"`

          default: bridge

    - `environment_id: string`

      Tagged ID of the created environment

    - `id: optional string`

      Unique identifier for the activity e.g. 'activity_abcd1234'

    - `created_at: optional string`

      When this activity occurred.

      format: date-time

    - `organization_id: optional string or null`

      Organization ID this activity is associated with

    - `organization_uuid: optional string or null`

      Organization UUID where the activity occurred. Null when the activity is not tied to an organization (for example, login and logout events or calls to the Compliance API).

  - `EnvironmentDeleted object`

    An environment was deleted.

    - `type: optional "environment_deleted"`

      default: environment_deleted

    - `actor: APIActor or UserActor or UnauthenticatedUserActor or 9 more`

      - `APIActor object`

        - `type: optional "api_actor"`

          default: api_actor

        - `api_key_id: string`

        - `ip_address: string`

        - `user_agent: string`

      - `UserActor object`

        - `type: optional "user_actor"`

          default: user_actor

        - `email_address: string`

          format: email

        - `ip_address: string`

        - `user_agent: string`

        - `user_id: string`

      - `UnauthenticatedUserActor object`

        - `type: optional "unauthenticated_user_actor"`

          default: unauthenticated_user_actor

        - `ip_address: string`

        - `user_agent: string`

        - `unauthenticated_email_address: optional string or null`

          format: email

      - `AnthropicActor object`

        - `type: optional "anthropic_actor"`

          default: anthropic_actor

        - `email_address: optional string or null`

          format: email

      - `SystemActor object`

        Automated background processing performed by Anthropic systems, acting
        without a user or customer credential.

        - `type: optional "system_actor"`

          default: system_actor

        - `service: optional string or null`

          Name of the automated process that performed the action, when known.

      - `AgentActor object`

        An agent acting under its own identity rather than a user's.

        - `type: optional "agent_actor"`

          default: agent_actor

        - `agent_id: string`

          The agent's ID, such as "cagt_01HX...".

      - `AdminAPIKeyActor object`

        - `type: optional "admin_api_key_actor"`

          default: admin_api_key_actor

        - `admin_api_key_id: string`

        - `ip_address: string`

        - `user_agent: string`

      - `ServiceAccountActor object`

        - `type: optional "service_account_actor"`

          default: service_account_actor

        - `ip_address: string`

        - `service_account_id: string`

        - `user_agent: string`

      - `ScimDirectorySyncActor object`

        - `type: optional "scim_directory_sync_actor"`

          default: scim_directory_sync_actor

        - `directory_id: string`

        - `workos_event_id: string`

        - `idp_connection_type: optional string or null`

      - `FederatedIdentityActor object`

        A federated external workload authenticated via a verified OIDC token.

        Carries the verified issuer, subject, and audience claims from the
        presented JWT.

        - `type: optional "federated_identity_actor"`

          default: federated_identity_actor

        - `issuer: string`

        - `subject: string`

        - `audience: optional array of string`

        - `ip_address: optional string or null`

        - `user_agent: optional string or null`

      - `FederatedActor object`

        An external identity asserted by a trusted provider — a cloud-provider
        gateway or a customer-registered federation issuer — acting without an
        Anthropic-provisioned account or service account.

        - `type: optional "federated_actor"`

          default: federated_actor

        - `provider: Aws or Azure or Gcp or Oidc`

          - `Aws object`

            Asserting party: the AWS account the organization is bound to.

            - `type: optional "aws"`

              default: aws

            - `account_id: string`

            - `signed_principal: string`

              The AWS-signed ARN of the IAM principal that requested the token.

          - `Azure object`

            Asserting party: the Azure subscription the organization is bound to.

            - `type: optional "azure"`

              default: azure

            - `subscription_id: string`

          - `Gcp object`

            Asserting party: the GCP project the organization is bound to.

            - `type: optional "gcp"`

              default: gcp

            - `project_number: string`

          - `Oidc object`

            Asserting party: a customer-registered OIDC federation issuer.

            - `type: optional "oidc"`

              default: oidc

            - `issuer: optional string or null`

              The federation issuer's URL. Null when the presented credential failed verification.

        - `ip_address: optional string or null`

        - `subject: optional string or null`

          The provider's verified identifier for the caller; its form depends on the provider.

        - `user_agent: optional string or null`

      - `AttestedDeviceActor object`

        An attested mobile device authenticated via Apple App Attest.

        - `type: optional "attested_device_actor"`

          default: attested_device_actor

        - `external_client_id: string`

        - `kid_hash: string`

        - `ip_address: optional string or null`

        - `user_agent: optional string or null`

    - `config: AnthropicCloud or Byoc or Bridge`

      Summary of the configuration the environment had when it was deleted

      - `AnthropicCloud object`

        An environment hosted by Anthropic (type `cloud` in the Claude API, a cloud environment in Claude Code): its networking mode, the size of its host allowlist, the size and SHA-256 digest of its init script, and how many environment variables and packages it sets.

        - `type: optional "anthropic_cloud"`

          default: anthropic_cloud

        - `networking_type: "custom_only" or "limited" or "package_managers_and_custom" or 2 more`

          Networking mode. Older records may say `package_managers_and_custom` or `custom_only`, earlier forms of `limited`.

          - `"custom_only"`

          - `"limited"`

          - `"package_managers_and_custom"`

          - `"unrestricted"`

          - `"unspecified"`

        - `init_script_sha256: optional string or null`

          SHA-256 digest (lowercase hex) of the init script's UTF-8 bytes; the digest of the empty string when no script is set. Lets an auditor match the event to the live script; the script itself is never recorded. May be absent on activities recorded before this field was introduced.

        - `init_script_size_bytes: optional number or null`

          Size of the init script (the setup script in Claude Code) in bytes; 0 when no script is set. May be absent on activities recorded before this field was introduced.

        - `num_allowed_hosts: optional number or null`

          Number of hosts on the environment's allowlist; unset when the networking mode carries no allowlist.

        - `num_environment_variables: optional number or null`

          Number of environment variables set. Variable names and values are never recorded. May be absent on activities recorded before this field was introduced.

        - `num_packages: optional number or null`

          Number of distinct package specs to install, counted across every package manager. Package specs are never recorded. May be absent on activities recorded before this field was introduced.

      - `Byoc object`

        A self-hosted environment, run on the customer's own infrastructure (type `self_hosted` in the Claude API).

        - `type: optional "byoc"`

          default: byoc

      - `Bridge object`

        An environment that represents a machine the customer runs, such as a laptop.

        - `type: optional "bridge"`

          default: bridge

    - `environment_id: string`

      Tagged ID of the deleted environment

    - `id: optional string`

      Unique identifier for the activity e.g. 'activity_abcd1234'

    - `created_at: optional string`

      When this activity occurred.

      format: date-time

    - `organization_id: optional string or null`

      Organization ID this activity is associated with

    - `organization_uuid: optional string or null`

      Organization UUID where the activity occurred. Null when the activity is not tied to an organization (for example, login and logout events or calls to the Compliance API).

  - `EnvironmentTokenMinted object`

    An environment access token, which the Claude Console calls an environment key, was generated.

    - `type: optional "environment_token_minted"`

      default: environment_token_minted

    - `actor: APIActor or UserActor or UnauthenticatedUserActor or 9 more`

      - `APIActor object`

        - `type: optional "api_actor"`

          default: api_actor

        - `api_key_id: string`

        - `ip_address: string`

        - `user_agent: string`

      - `UserActor object`

        - `type: optional "user_actor"`

          default: user_actor

        - `email_address: string`

          format: email

        - `ip_address: string`

        - `user_agent: string`

        - `user_id: string`

      - `UnauthenticatedUserActor object`

        - `type: optional "unauthenticated_user_actor"`

          default: unauthenticated_user_actor

        - `ip_address: string`

        - `user_agent: string`

        - `unauthenticated_email_address: optional string or null`

          format: email

      - `AnthropicActor object`

        - `type: optional "anthropic_actor"`

          default: anthropic_actor

        - `email_address: optional string or null`

          format: email

      - `SystemActor object`

        Automated background processing performed by Anthropic systems, acting
        without a user or customer credential.

        - `type: optional "system_actor"`

          default: system_actor

        - `service: optional string or null`

          Name of the automated process that performed the action, when known.

      - `AgentActor object`

        An agent acting under its own identity rather than a user's.

        - `type: optional "agent_actor"`

          default: agent_actor

        - `agent_id: string`

          The agent's ID, such as "cagt_01HX...".

      - `AdminAPIKeyActor object`

        - `type: optional "admin_api_key_actor"`

          default: admin_api_key_actor

        - `admin_api_key_id: string`

        - `ip_address: string`

        - `user_agent: string`

      - `ServiceAccountActor object`

        - `type: optional "service_account_actor"`

          default: service_account_actor

        - `ip_address: string`

        - `service_account_id: string`

        - `user_agent: string`

      - `ScimDirectorySyncActor object`

        - `type: optional "scim_directory_sync_actor"`

          default: scim_directory_sync_actor

        - `directory_id: string`

        - `workos_event_id: string`

        - `idp_connection_type: optional string or null`

      - `FederatedIdentityActor object`

        A federated external workload authenticated via a verified OIDC token.

        Carries the verified issuer, subject, and audience claims from the
        presented JWT.

        - `type: optional "federated_identity_actor"`

          default: federated_identity_actor

        - `issuer: string`

        - `subject: string`

        - `audience: optional array of string`

        - `ip_address: optional string or null`

        - `user_agent: optional string or null`

      - `FederatedActor object`

        An external identity asserted by a trusted provider — a cloud-provider
        gateway or a customer-registered federation issuer — acting without an
        Anthropic-provisioned account or service account.

        - `type: optional "federated_actor"`

          default: federated_actor

        - `provider: Aws or Azure or Gcp or Oidc`

          - `Aws object`

            Asserting party: the AWS account the organization is bound to.

            - `type: optional "aws"`

              default: aws

            - `account_id: string`

            - `signed_principal: string`

              The AWS-signed ARN of the IAM principal that requested the token.

          - `Azure object`

            Asserting party: the Azure subscription the organization is bound to.

            - `type: optional "azure"`

              default: azure

            - `subscription_id: string`

          - `Gcp object`

            Asserting party: the GCP project the organization is bound to.

            - `type: optional "gcp"`

              default: gcp

            - `project_number: string`

          - `Oidc object`

            Asserting party: a customer-registered OIDC federation issuer.

            - `type: optional "oidc"`

              default: oidc

            - `issuer: optional string or null`

              The federation issuer's URL. Null when the presented credential failed verification.

        - `ip_address: optional string or null`

        - `subject: optional string or null`

          The provider's verified identifier for the caller; its form depends on the provider.

        - `user_agent: optional string or null`

      - `AttestedDeviceActor object`

        An attested mobile device authenticated via Apple App Attest.

        - `type: optional "attested_device_actor"`

          default: attested_device_actor

        - `external_client_id: string`

        - `kid_hash: string`

        - `ip_address: optional string or null`

        - `user_agent: optional string or null`

    - `environment_id: string`

      Tagged ID of the environment the token grants access to

    - `token_id: string`

      Tagged ID of the generated token

    - `id: optional string`

      Unique identifier for the activity e.g. 'activity_abcd1234'

    - `created_at: optional string`

      When this activity occurred.

      format: date-time

    - `organization_id: optional string or null`

      Organization ID this activity is associated with

    - `organization_uuid: optional string or null`

      Organization UUID where the activity occurred. Null when the activity is not tied to an organization (for example, login and logout events or calls to the Compliance API).

    - `token_name: optional string or null`

      Name given to the token when it was generated, if any

    - `workspace_id: optional string or null`

      Tagged ID of the workspace given when the token was generated; unset when none was given, which means the organization's default workspace, if any

  - `EnvironmentTokenRevoked object`

    An environment access token, which the Claude Console calls an environment key, was revoked.

    - `type: optional "environment_token_revoked"`

      default: environment_token_revoked

    - `actor: APIActor or UserActor or UnauthenticatedUserActor or 9 more`

      - `APIActor object`

        - `type: optional "api_actor"`

          default: api_actor

        - `api_key_id: string`

        - `ip_address: string`

        - `user_agent: string`

      - `UserActor object`

        - `type: optional "user_actor"`

          default: user_actor

        - `email_address: string`

          format: email

        - `ip_address: string`

        - `user_agent: string`

        - `user_id: string`

      - `UnauthenticatedUserActor object`

        - `type: optional "unauthenticated_user_actor"`

          default: unauthenticated_user_actor

        - `ip_address: string`

        - `user_agent: string`

        - `unauthenticated_email_address: optional string or null`

          format: email

      - `AnthropicActor object`

        - `type: optional "anthropic_actor"`

          default: anthropic_actor

        - `email_address: optional string or null`

          format: email

      - `SystemActor object`

        Automated background processing performed by Anthropic systems, acting
        without a user or customer credential.

        - `type: optional "system_actor"`

          default: system_actor

        - `service: optional string or null`

          Name of the automated process that performed the action, when known.

      - `AgentActor object`

        An agent acting under its own identity rather than a user's.

        - `type: optional "agent_actor"`

          default: agent_actor

        - `agent_id: string`

          The agent's ID, such as "cagt_01HX...".

      - `AdminAPIKeyActor object`

        - `type: optional "admin_api_key_actor"`

          default: admin_api_key_actor

        - `admin_api_key_id: string`

        - `ip_address: string`

        - `user_agent: string`

      - `ServiceAccountActor object`

        - `type: optional "service_account_actor"`

          default: service_account_actor

        - `ip_address: string`

        - `service_account_id: string`

        - `user_agent: string`

      - `ScimDirectorySyncActor object`

        - `type: optional "scim_directory_sync_actor"`

          default: scim_directory_sync_actor

        - `directory_id: string`

        - `workos_event_id: string`

        - `idp_connection_type: optional string or null`

      - `FederatedIdentityActor object`

        A federated external workload authenticated via a verified OIDC token.

        Carries the verified issuer, subject, and audience claims from the
        presented JWT.

        - `type: optional "federated_identity_actor"`

          default: federated_identity_actor

        - `issuer: string`

        - `subject: string`

        - `audience: optional array of string`

        - `ip_address: optional string or null`

        - `user_agent: optional string or null`

      - `FederatedActor object`

        An external identity asserted by a trusted provider — a cloud-provider
        gateway or a customer-registered federation issuer — acting without an
        Anthropic-provisioned account or service account.

        - `type: optional "federated_actor"`

          default: federated_actor

        - `provider: Aws or Azure or Gcp or Oidc`

          - `Aws object`

            Asserting party: the AWS account the organization is bound to.

            - `type: optional "aws"`

              default: aws

            - `account_id: string`

            - `signed_principal: string`

              The AWS-signed ARN of the IAM principal that requested the token.

          - `Azure object`

            Asserting party: the Azure subscription the organization is bound to.

            - `type: optional "azure"`

              default: azure

            - `subscription_id: string`

          - `Gcp object`

            Asserting party: the GCP project the organization is bound to.

            - `type: optional "gcp"`

              default: gcp

            - `project_number: string`

          - `Oidc object`

            Asserting party: a customer-registered OIDC federation issuer.

            - `type: optional "oidc"`

              default: oidc

            - `issuer: optional string or null`

              The federation issuer's URL. Null when the presented credential failed verification.

        - `ip_address: optional string or null`

        - `subject: optional string or null`

          The provider's verified identifier for the caller; its form depends on the provider.

        - `user_agent: optional string or null`

      - `AttestedDeviceActor object`

        An attested mobile device authenticated via Apple App Attest.

        - `type: optional "attested_device_actor"`

          default: attested_device_actor

        - `external_client_id: string`

        - `kid_hash: string`

        - `ip_address: optional string or null`

        - `user_agent: optional string or null`

    - `environment_id: string`

      Tagged ID of the environment the token granted access to

    - `token_id: string`

      Tagged ID of the revoked token

    - `id: optional string`

      Unique identifier for the activity e.g. 'activity_abcd1234'

    - `created_at: optional string`

      When this activity occurred.

      format: date-time

    - `organization_id: optional string or null`

      Organization ID this activity is associated with

    - `organization_uuid: optional string or null`

      Organization UUID where the activity occurred. Null when the activity is not tied to an organization (for example, login and logout events or calls to the Compliance API).

    - `workspace_id: optional string or null`

      Tagged ID of the workspace given when the token was revoked; unset when none was given, which means the organization's default workspace, if any

  - `EnvironmentUpdated object`

    An environment was updated.

    - `type: optional "environment_updated"`

      default: environment_updated

    - `actor: APIActor or UserActor or UnauthenticatedUserActor or 9 more`

      - `APIActor object`

        - `type: optional "api_actor"`

          default: api_actor

        - `api_key_id: string`

        - `ip_address: string`

        - `user_agent: string`

      - `UserActor object`

        - `type: optional "user_actor"`

          default: user_actor

        - `email_address: string`

          format: email

        - `ip_address: string`

        - `user_agent: string`

        - `user_id: string`

      - `UnauthenticatedUserActor object`

        - `type: optional "unauthenticated_user_actor"`

          default: unauthenticated_user_actor

        - `ip_address: string`

        - `user_agent: string`

        - `unauthenticated_email_address: optional string or null`

          format: email

      - `AnthropicActor object`

        - `type: optional "anthropic_actor"`

          default: anthropic_actor

        - `email_address: optional string or null`

          format: email

      - `SystemActor object`

        Automated background processing performed by Anthropic systems, acting
        without a user or customer credential.

        - `type: optional "system_actor"`

          default: system_actor

        - `service: optional string or null`

          Name of the automated process that performed the action, when known.

      - `AgentActor object`

        An agent acting under its own identity rather than a user's.

        - `type: optional "agent_actor"`

          default: agent_actor

        - `agent_id: string`

          The agent's ID, such as "cagt_01HX...".

      - `AdminAPIKeyActor object`

        - `type: optional "admin_api_key_actor"`

          default: admin_api_key_actor

        - `admin_api_key_id: string`

        - `ip_address: string`

        - `user_agent: string`

      - `ServiceAccountActor object`

        - `type: optional "service_account_actor"`

          default: service_account_actor

        - `ip_address: string`

        - `service_account_id: string`

        - `user_agent: string`

      - `ScimDirectorySyncActor object`

        - `type: optional "scim_directory_sync_actor"`

          default: scim_directory_sync_actor

        - `directory_id: string`

        - `workos_event_id: string`

        - `idp_connection_type: optional string or null`

      - `FederatedIdentityActor object`

        A federated external workload authenticated via a verified OIDC token.

        Carries the verified issuer, subject, and audience claims from the
        presented JWT.

        - `type: optional "federated_identity_actor"`

          default: federated_identity_actor

        - `issuer: string`

        - `subject: string`

        - `audience: optional array of string`

        - `ip_address: optional string or null`

        - `user_agent: optional string or null`

      - `FederatedActor object`

        An external identity asserted by a trusted provider — a cloud-provider
        gateway or a customer-registered federation issuer — acting without an
        Anthropic-provisioned account or service account.

        - `type: optional "federated_actor"`

          default: federated_actor

        - `provider: Aws or Azure or Gcp or Oidc`

          - `Aws object`

            Asserting party: the AWS account the organization is bound to.

            - `type: optional "aws"`

              default: aws

            - `account_id: string`

            - `signed_principal: string`

              The AWS-signed ARN of the IAM principal that requested the token.

          - `Azure object`

            Asserting party: the Azure subscription the organization is bound to.

            - `type: optional "azure"`

              default: azure

            - `subscription_id: string`

          - `Gcp object`

            Asserting party: the GCP project the organization is bound to.

            - `type: optional "gcp"`

              default: gcp

            - `project_number: string`

          - `Oidc object`

            Asserting party: a customer-registered OIDC federation issuer.

            - `type: optional "oidc"`

              default: oidc

            - `issuer: optional string or null`

              The federation issuer's URL. Null when the presented credential failed verification.

        - `ip_address: optional string or null`

        - `subject: optional string or null`

          The provider's verified identifier for the caller; its form depends on the provider.

        - `user_agent: optional string or null`

      - `AttestedDeviceActor object`

        An attested mobile device authenticated via Apple App Attest.

        - `type: optional "attested_device_actor"`

          default: attested_device_actor

        - `external_client_id: string`

        - `kid_hash: string`

        - `ip_address: optional string or null`

        - `user_agent: optional string or null`

    - `environment_id: string`

      Tagged ID of the updated environment

    - `updates: array of Name or Description or Visibility or 6 more`

      The field-level changes applied in this update

      - `Name object`

        The environment's name was changed; the name itself is never recorded.

        - `type: optional "name"`

          default: name

      - `Description object`

        The environment's description was changed; the description itself is never recorded.

        - `type: optional "description"`

          default: description

      - `Visibility object`

        The environment's visibility scope was changed.

        - `type: optional "visibility"`

          default: visibility

        - `current_scope: optional "account" or "organization" or "unspecified" or null`

          Visibility scope after the change.

          - `"account"`

          - `"organization"`

          - `"unspecified"`

        - `previous_scope: optional "account" or "organization" or "unspecified" or null`

          Visibility scope before the change.

          - `"account"`

          - `"organization"`

          - `"unspecified"`

      - `Network object`

        The environment's networking settings were changed: its mode, its host allowlist, or whether package-manager or MCP server egress is allowed. On older records the mode may be `package_managers_and_custom` or `custom_only`, earlier forms of `limited`.

        - `type: optional "network"`

          default: network

        - `current_value: "custom_only" or "limited" or "package_managers_and_custom" or 2 more`

          Networking mode after the change.

          - `"custom_only"`

          - `"limited"`

          - `"package_managers_and_custom"`

          - `"unrestricted"`

          - `"unspecified"`

        - `previous_value: "custom_only" or "limited" or "package_managers_and_custom" or 2 more`

          Networking mode before the change.

          - `"custom_only"`

          - `"limited"`

          - `"package_managers_and_custom"`

          - `"unrestricted"`

          - `"unspecified"`

        - `current_allow_mcp_servers: optional boolean or null`

          Whether MCP server egress is allowed after the change; unset when the new networking mode has no such setting.

        - `current_allow_package_managers: optional boolean or null`

          Whether package-manager egress is allowed after the change; unset when the new networking mode has no such setting.

        - `current_num_allowed_hosts: optional number or null`

          Number of allowlisted hosts after the change; unset when the new networking mode carries no allowlist.

        - `num_added_hosts: optional number or null`

          Number of hosts added to the allowlist; unset when either side of the change carried no allowlist.

        - `num_removed_hosts: optional number or null`

          Number of hosts removed from the allowlist; unset when either side of the change carried no allowlist.

        - `previous_allow_mcp_servers: optional boolean or null`

          Whether MCP server egress was allowed before the change; unset when the previous networking mode has no such setting.

        - `previous_allow_package_managers: optional boolean or null`

          Whether package-manager egress was allowed before the change; unset when the previous networking mode has no such setting.

        - `previous_num_allowed_hosts: optional number or null`

          Number of allowlisted hosts before the change; unset when the previous networking mode carried no allowlist.

      - `Metadata object`

        The environment's metadata was changed; only the number of keys is recorded.

        - `type: optional "metadata"`

          default: metadata

        - `current_num_keys: number`

          Number of metadata keys after the change.

        - `previous_num_keys: number`

          Number of metadata keys before the change.

      - `InitScript object`

        The environment's init script (the setup script in Claude Code) was changed; only its size and SHA-256 digest before and after are recorded.

        - `type: optional "init_script"`

          default: init_script

        - `current_sha256: string`

          SHA-256 digest (lowercase hex) of the init script's UTF-8 bytes after the change; the digest of the empty string when no script is set.

        - `current_size_bytes: number`

          Size of the init script in bytes after the change; 0 when no script is set.

        - `previous_sha256: string`

          SHA-256 digest (lowercase hex) of the init script's UTF-8 bytes before the change; the digest of the empty string when no script was set. Lets an auditor match an event to the live script and detect a swap to a different script of the same length; the script itself is never recorded.

        - `previous_size_bytes: number`

          Size of the init script in bytes before the change; 0 when no script was set.

      - `EnvironmentVariables object`

        The environment variables were changed; only key counts are recorded, never variable names or values.

        - `type: optional "environment_variables"`

          default: environment_variables

        - `current_num_keys: number`

          Number of environment variables after the change.

        - `num_added_keys: number`

          Number of environment variables added.

        - `num_changed_keys: number`

          Number of environment variables whose value changed.

        - `num_removed_keys: number`

          Number of environment variables removed.

        - `previous_num_keys: number`

          Number of environment variables before the change.

      - `Packages object`

        The environment's packages to install were changed; only distinct-spec counts across every package manager are recorded, never the specs. A version change counts as one removed and one added.

        - `type: optional "packages"`

          default: packages

        - `current_num_packages: number`

          Number of distinct package specs to install after the change.

        - `num_added_packages: number`

          Number of package specs added under any package manager.

        - `num_removed_packages: number`

          Number of package specs removed under any package manager.

        - `previous_num_packages: number`

          Number of distinct package specs to install before the change, counted across every package manager.

      - `Products object`

        The products that may start new sessions in the environment were set, or may have been where the outcome of a failed change is not known. The earlier list is not recorded.

        - `type: optional "products"`

          default: products

        - `current_products: optional array of string`

          Names of the products that may start new sessions in the environment after the change, such as `claude_tag`; empty when every product may.

    - `id: optional string`

      Unique identifier for the activity e.g. 'activity_abcd1234'

    - `created_at: optional string`

      When this activity occurred.

      format: date-time

    - `organization_id: optional string or null`

      Organization ID this activity is associated with

    - `organization_uuid: optional string or null`

      Organization UUID where the activity occurred. Null when the activity is not tied to an organization (for example, login and logout events or calls to the Compliance API).

  - `ExtraUsageBillingEnabled object`

    Usage credit billing was enabled for an organization.

    - `type: optional "extra_usage_billing_enabled"`

      default: extra_usage_billing_enabled

    - `actor: APIActor or UserActor or UnauthenticatedUserActor or 9 more`

      - `APIActor object`

        - `type: optional "api_actor"`

          default: api_actor

        - `api_key_id: string`

        - `ip_address: string`

        - `user_agent: string`

      - `UserActor object`

        - `type: optional "user_actor"`

          default: user_actor

        - `email_address: string`

          format: email

        - `ip_address: string`

        - `user_agent: string`

        - `user_id: string`

      - `UnauthenticatedUserActor object`

        - `type: optional "unauthenticated_user_actor"`

          default: unauthenticated_user_actor

        - `ip_address: string`

        - `user_agent: string`

        - `unauthenticated_email_address: optional string or null`

          format: email

      - `AnthropicActor object`

        - `type: optional "anthropic_actor"`

          default: anthropic_actor

        - `email_address: optional string or null`

          format: email

      - `SystemActor object`

        Automated background processing performed by Anthropic systems, acting
        without a user or customer credential.

        - `type: optional "system_actor"`

          default: system_actor

        - `service: optional string or null`

          Name of the automated process that performed the action, when known.

      - `AgentActor object`

        An agent acting under its own identity rather than a user's.

        - `type: optional "agent_actor"`

          default: agent_actor

        - `agent_id: string`

          The agent's ID, such as "cagt_01HX...".

      - `AdminAPIKeyActor object`

        - `type: optional "admin_api_key_actor"`

          default: admin_api_key_actor

        - `admin_api_key_id: string`

        - `ip_address: string`

        - `user_agent: string`

      - `ServiceAccountActor object`

        - `type: optional "service_account_actor"`

          default: service_account_actor

        - `ip_address: string`

        - `service_account_id: string`

        - `user_agent: string`

      - `ScimDirectorySyncActor object`

        - `type: optional "scim_directory_sync_actor"`

          default: scim_directory_sync_actor

        - `directory_id: string`

        - `workos_event_id: string`

        - `idp_connection_type: optional string or null`

      - `FederatedIdentityActor object`

        A federated external workload authenticated via a verified OIDC token.

        Carries the verified issuer, subject, and audience claims from the
        presented JWT.

        - `type: optional "federated_identity_actor"`

          default: federated_identity_actor

        - `issuer: string`

        - `subject: string`

        - `audience: optional array of string`

        - `ip_address: optional string or null`

        - `user_agent: optional string or null`

      - `FederatedActor object`

        An external identity asserted by a trusted provider — a cloud-provider
        gateway or a customer-registered federation issuer — acting without an
        Anthropic-provisioned account or service account.

        - `type: optional "federated_actor"`

          default: federated_actor

        - `provider: Aws or Azure or Gcp or Oidc`

          - `Aws object`

            Asserting party: the AWS account the organization is bound to.

            - `type: optional "aws"`

              default: aws

            - `account_id: string`

            - `signed_principal: string`

              The AWS-signed ARN of the IAM principal that requested the token.

          - `Azure object`

            Asserting party: the Azure subscription the organization is bound to.

            - `type: optional "azure"`

              default: azure

            - `subscription_id: string`

          - `Gcp object`

            Asserting party: the GCP project the organization is bound to.

            - `type: optional "gcp"`

              default: gcp

            - `project_number: string`

          - `Oidc object`

            Asserting party: a customer-registered OIDC federation issuer.

            - `type: optional "oidc"`

              default: oidc

            - `issuer: optional string or null`

              The federation issuer's URL. Null when the presented credential failed verification.

        - `ip_address: optional string or null`

        - `subject: optional string or null`

          The provider's verified identifier for the caller; its form depends on the provider.

        - `user_agent: optional string or null`

      - `AttestedDeviceActor object`

        An attested mobile device authenticated via Apple App Attest.

        - `type: optional "attested_device_actor"`

          default: attested_device_actor

        - `external_client_id: string`

        - `kid_hash: string`

        - `ip_address: optional string or null`

        - `user_agent: optional string or null`

    - `id: optional string`

      Unique identifier for the activity e.g. 'activity_abcd1234'

    - `created_at: optional string`

      When this activity occurred.

      format: date-time

    - `organization_id: optional string or null`

      Organization ID this activity is associated with

    - `organization_uuid: optional string or null`

      Organization UUID where the activity occurred. Null when the activity is not tied to an organization (for example, login and logout events or calls to the Compliance API).

  - `ExtraUsageCreditGranted object`

    A promotional usage credit grant was claimed.

    - `type: optional "extra_usage_credit_granted"`

      default: extra_usage_credit_granted

    - `actor: APIActor or UserActor or UnauthenticatedUserActor or 9 more`

      - `APIActor object`

        - `type: optional "api_actor"`

          default: api_actor

        - `api_key_id: string`

        - `ip_address: string`

        - `user_agent: string`

      - `UserActor object`

        - `type: optional "user_actor"`

          default: user_actor

        - `email_address: string`

          format: email

        - `ip_address: string`

        - `user_agent: string`

        - `user_id: string`

      - `UnauthenticatedUserActor object`

        - `type: optional "unauthenticated_user_actor"`

          default: unauthenticated_user_actor

        - `ip_address: string`

        - `user_agent: string`

        - `unauthenticated_email_address: optional string or null`

          format: email

      - `AnthropicActor object`

        - `type: optional "anthropic_actor"`

          default: anthropic_actor

        - `email_address: optional string or null`

          format: email

      - `SystemActor object`

        Automated background processing performed by Anthropic systems, acting
        without a user or customer credential.

        - `type: optional "system_actor"`

          default: system_actor

        - `service: optional string or null`

          Name of the automated process that performed the action, when known.

      - `AgentActor object`

        An agent acting under its own identity rather than a user's.

        - `type: optional "agent_actor"`

          default: agent_actor

        - `agent_id: string`

          The agent's ID, such as "cagt_01HX...".

      - `AdminAPIKeyActor object`

        - `type: optional "admin_api_key_actor"`

          default: admin_api_key_actor

        - `admin_api_key_id: string`

        - `ip_address: string`

        - `user_agent: string`

      - `ServiceAccountActor object`

        - `type: optional "service_account_actor"`

          default: service_account_actor

        - `ip_address: string`

        - `service_account_id: string`

        - `user_agent: string`

      - `ScimDirectorySyncActor object`

        - `type: optional "scim_directory_sync_actor"`

          default: scim_directory_sync_actor

        - `directory_id: string`

        - `workos_event_id: string`

        - `idp_connection_type: optional string or null`

      - `FederatedIdentityActor object`

        A federated external workload authenticated via a verified OIDC token.

        Carries the verified issuer, subject, and audience claims from the
        presented JWT.

        - `type: optional "federated_identity_actor"`

          default: federated_identity_actor

        - `issuer: string`

        - `subject: string`

        - `audience: optional array of string`

        - `ip_address: optional string or null`

        - `user_agent: optional string or null`

      - `FederatedActor object`

        An external identity asserted by a trusted provider — a cloud-provider
        gateway or a customer-registered federation issuer — acting without an
        Anthropic-provisioned account or service account.

        - `type: optional "federated_actor"`

          default: federated_actor

        - `provider: Aws or Azure or Gcp or Oidc`

          - `Aws object`

            Asserting party: the AWS account the organization is bound to.

            - `type: optional "aws"`

              default: aws

            - `account_id: string`

            - `signed_principal: string`

              The AWS-signed ARN of the IAM principal that requested the token.

          - `Azure object`

            Asserting party: the Azure subscription the organization is bound to.

            - `type: optional "azure"`

              default: azure

            - `subscription_id: string`

          - `Gcp object`

            Asserting party: the GCP project the organization is bound to.

            - `type: optional "gcp"`

              default: gcp

            - `project_number: string`

          - `Oidc object`

            Asserting party: a customer-registered OIDC federation issuer.

            - `type: optional "oidc"`

              default: oidc

            - `issuer: optional string or null`

              The federation issuer's URL. Null when the presented credential failed verification.

        - `ip_address: optional string or null`

        - `subject: optional string or null`

          The provider's verified identifier for the caller; its form depends on the provider.

        - `user_agent: optional string or null`

      - `AttestedDeviceActor object`

        An attested mobile device authenticated via Apple App Attest.

        - `type: optional "attested_device_actor"`

          default: attested_device_actor

        - `external_client_id: string`

        - `kid_hash: string`

        - `ip_address: optional string or null`

        - `user_agent: optional string or null`

    - `id: optional string`

      Unique identifier for the activity e.g. 'activity_abcd1234'

    - `created_at: optional string`

      When this activity occurred.

      format: date-time

    - `organization_id: optional string or null`

      Organization ID this activity is associated with

    - `organization_uuid: optional string or null`

      Organization UUID where the activity occurred. Null when the activity is not tied to an organization (for example, login and logout events or calls to the Compliance API).

  - `ExtraUsageSpendLimitCreated object`

    Usage credit spend limit was created.

    - `type: optional "extra_usage_spend_limit_created"`

      default: extra_usage_spend_limit_created

    - `actor: APIActor or UserActor or UnauthenticatedUserActor or 9 more`

      - `APIActor object`

        - `type: optional "api_actor"`

          default: api_actor

        - `api_key_id: string`

        - `ip_address: string`

        - `user_agent: string`

      - `UserActor object`

        - `type: optional "user_actor"`

          default: user_actor

        - `email_address: string`

          format: email

        - `ip_address: string`

        - `user_agent: string`

        - `user_id: string`

      - `UnauthenticatedUserActor object`

        - `type: optional "unauthenticated_user_actor"`

          default: unauthenticated_user_actor

        - `ip_address: string`

        - `user_agent: string`

        - `unauthenticated_email_address: optional string or null`

          format: email

      - `AnthropicActor object`

        - `type: optional "anthropic_actor"`

          default: anthropic_actor

        - `email_address: optional string or null`

          format: email

      - `SystemActor object`

        Automated background processing performed by Anthropic systems, acting
        without a user or customer credential.

        - `type: optional "system_actor"`

          default: system_actor

        - `service: optional string or null`

          Name of the automated process that performed the action, when known.

      - `AgentActor object`

        An agent acting under its own identity rather than a user's.

        - `type: optional "agent_actor"`

          default: agent_actor

        - `agent_id: string`

          The agent's ID, such as "cagt_01HX...".

      - `AdminAPIKeyActor object`

        - `type: optional "admin_api_key_actor"`

          default: admin_api_key_actor

        - `admin_api_key_id: string`

        - `ip_address: string`

        - `user_agent: string`

      - `ServiceAccountActor object`

        - `type: optional "service_account_actor"`

          default: service_account_actor

        - `ip_address: string`

        - `service_account_id: string`

        - `user_agent: string`

      - `ScimDirectorySyncActor object`

        - `type: optional "scim_directory_sync_actor"`

          default: scim_directory_sync_actor

        - `directory_id: string`

        - `workos_event_id: string`

        - `idp_connection_type: optional string or null`

      - `FederatedIdentityActor object`

        A federated external workload authenticated via a verified OIDC token.

        Carries the verified issuer, subject, and audience claims from the
        presented JWT.

        - `type: optional "federated_identity_actor"`

          default: federated_identity_actor

        - `issuer: string`

        - `subject: string`

        - `audience: optional array of string`

        - `ip_address: optional string or null`

        - `user_agent: optional string or null`

      - `FederatedActor object`

        An external identity asserted by a trusted provider — a cloud-provider
        gateway or a customer-registered federation issuer — acting without an
        Anthropic-provisioned account or service account.

        - `type: optional "federated_actor"`

          default: federated_actor

        - `provider: Aws or Azure or Gcp or Oidc`

          - `Aws object`

            Asserting party: the AWS account the organization is bound to.

            - `type: optional "aws"`

              default: aws

            - `account_id: string`

            - `signed_principal: string`

              The AWS-signed ARN of the IAM principal that requested the token.

          - `Azure object`

            Asserting party: the Azure subscription the organization is bound to.

            - `type: optional "azure"`

              default: azure

            - `subscription_id: string`

          - `Gcp object`

            Asserting party: the GCP project the organization is bound to.

            - `type: optional "gcp"`

              default: gcp

            - `project_number: string`

          - `Oidc object`

            Asserting party: a customer-registered OIDC federation issuer.

            - `type: optional "oidc"`

              default: oidc

            - `issuer: optional string or null`

              The federation issuer's URL. Null when the presented credential failed verification.

        - `ip_address: optional string or null`

        - `subject: optional string or null`

          The provider's verified identifier for the caller; its form depends on the provider.

        - `user_agent: optional string or null`

      - `AttestedDeviceActor object`

        An attested mobile device authenticated via Apple App Attest.

        - `type: optional "attested_device_actor"`

          default: attested_device_actor

        - `external_client_id: string`

        - `kid_hash: string`

        - `ip_address: optional string or null`

        - `user_agent: optional string or null`

    - `id: optional string`

      Unique identifier for the activity e.g. 'activity_abcd1234'

    - `amount: optional number or null`

      The monthly credit limit amount in minor units (e.g. cents).

    - `created_at: optional string`

      When this activity occurred.

      format: date-time

    - `is_enabled: optional boolean or null`

      Whether the spend limit is enabled.

    - `limit_type: optional string or null`

      The type of spend limit created (e.g. organization, seat_tier, member, service, group).

    - `organization_id: optional string or null`

      Organization ID this activity is associated with

    - `organization_uuid: optional string or null`

      Organization UUID where the activity occurred. Null when the activity is not tied to an organization (for example, login and logout events or calls to the Compliance API).

    - `spend_limit_id: optional string or null`

      Tagged ID of the spend limit.

    - `user_id: optional string or null`

      **Deprecated**

      Deprecated. Tagged ID of the admin who performed the action — not the target member. Use `spend_limit_id` to look up the target member.

  - `ExtraUsageSpendLimitDeleted object`

    Usage credit spend limit was deleted.

    - `type: optional "extra_usage_spend_limit_deleted"`

      default: extra_usage_spend_limit_deleted

    - `actor: APIActor or UserActor or UnauthenticatedUserActor or 9 more`

      - `APIActor object`

        - `type: optional "api_actor"`

          default: api_actor

        - `api_key_id: string`

        - `ip_address: string`

        - `user_agent: string`

      - `UserActor object`

        - `type: optional "user_actor"`

          default: user_actor

        - `email_address: string`

          format: email

        - `ip_address: string`

        - `user_agent: string`

        - `user_id: string`

      - `UnauthenticatedUserActor object`

        - `type: optional "unauthenticated_user_actor"`

          default: unauthenticated_user_actor

        - `ip_address: string`

        - `user_agent: string`

        - `unauthenticated_email_address: optional string or null`

          format: email

      - `AnthropicActor object`

        - `type: optional "anthropic_actor"`

          default: anthropic_actor

        - `email_address: optional string or null`

          format: email

      - `SystemActor object`

        Automated background processing performed by Anthropic systems, acting
        without a user or customer credential.

        - `type: optional "system_actor"`

          default: system_actor

        - `service: optional string or null`

          Name of the automated process that performed the action, when known.

      - `AgentActor object`

        An agent acting under its own identity rather than a user's.

        - `type: optional "agent_actor"`

          default: agent_actor

        - `agent_id: string`

          The agent's ID, such as "cagt_01HX...".

      - `AdminAPIKeyActor object`

        - `type: optional "admin_api_key_actor"`

          default: admin_api_key_actor

        - `admin_api_key_id: string`

        - `ip_address: string`

        - `user_agent: string`

      - `ServiceAccountActor object`

        - `type: optional "service_account_actor"`

          default: service_account_actor

        - `ip_address: string`

        - `service_account_id: string`

        - `user_agent: string`

      - `ScimDirectorySyncActor object`

        - `type: optional "scim_directory_sync_actor"`

          default: scim_directory_sync_actor

        - `directory_id: string`

        - `workos_event_id: string`

        - `idp_connection_type: optional string or null`

      - `FederatedIdentityActor object`

        A federated external workload authenticated via a verified OIDC token.

        Carries the verified issuer, subject, and audience claims from the
        presented JWT.

        - `type: optional "federated_identity_actor"`

          default: federated_identity_actor

        - `issuer: string`

        - `subject: string`

        - `audience: optional array of string`

        - `ip_address: optional string or null`

        - `user_agent: optional string or null`

      - `FederatedActor object`

        An external identity asserted by a trusted provider — a cloud-provider
        gateway or a customer-registered federation issuer — acting without an
        Anthropic-provisioned account or service account.

        - `type: optional "federated_actor"`

          default: federated_actor

        - `provider: Aws or Azure or Gcp or Oidc`

          - `Aws object`

            Asserting party: the AWS account the organization is bound to.

            - `type: optional "aws"`

              default: aws

            - `account_id: string`

            - `signed_principal: string`

              The AWS-signed ARN of the IAM principal that requested the token.

          - `Azure object`

            Asserting party: the Azure subscription the organization is bound to.

            - `type: optional "azure"`

              default: azure

            - `subscription_id: string`

          - `Gcp object`

            Asserting party: the GCP project the organization is bound to.

            - `type: optional "gcp"`

              default: gcp

            - `project_number: string`

          - `Oidc object`

            Asserting party: a customer-registered OIDC federation issuer.

            - `type: optional "oidc"`

              default: oidc

            - `issuer: optional string or null`

              The federation issuer's URL. Null when the presented credential failed verification.

        - `ip_address: optional string or null`

        - `subject: optional string or null`

          The provider's verified identifier for the caller; its form depends on the provider.

        - `user_agent: optional string or null`

      - `AttestedDeviceActor object`

        An attested mobile device authenticated via Apple App Attest.

        - `type: optional "attested_device_actor"`

          default: attested_device_actor

        - `external_client_id: string`

        - `kid_hash: string`

        - `ip_address: optional string or null`

        - `user_agent: optional string or null`

    - `id: optional string`

      Unique identifier for the activity e.g. 'activity_abcd1234'

    - `created_at: optional string`

      When this activity occurred.

      format: date-time

    - `organization_id: optional string or null`

      Organization ID this activity is associated with

    - `organization_uuid: optional string or null`

      Organization UUID where the activity occurred. Null when the activity is not tied to an organization (for example, login and logout events or calls to the Compliance API).

    - `spend_limit_id: optional string or null`

      Tagged ID of the spend limit.

    - `user_id: optional string or null`

      **Deprecated**

      Deprecated. Tagged ID of the admin who performed the action — not the target member. Use `spend_limit_id` to look up the target member.

  - `ExtraUsageSpendLimitIncreaseRequestApproved object`

    A usage credit spend limit increase request was approved.

    - `type: optional "extra_usage_spend_limit_increase_request_approved"`

      default: extra_usage_spend_limit_increase_request_approved

    - `actor: APIActor or UserActor or UnauthenticatedUserActor or 9 more`

      - `APIActor object`

        - `type: optional "api_actor"`

          default: api_actor

        - `api_key_id: string`

        - `ip_address: string`

        - `user_agent: string`

      - `UserActor object`

        - `type: optional "user_actor"`

          default: user_actor

        - `email_address: string`

          format: email

        - `ip_address: string`

        - `user_agent: string`

        - `user_id: string`

      - `UnauthenticatedUserActor object`

        - `type: optional "unauthenticated_user_actor"`

          default: unauthenticated_user_actor

        - `ip_address: string`

        - `user_agent: string`

        - `unauthenticated_email_address: optional string or null`

          format: email

      - `AnthropicActor object`

        - `type: optional "anthropic_actor"`

          default: anthropic_actor

        - `email_address: optional string or null`

          format: email

      - `SystemActor object`

        Automated background processing performed by Anthropic systems, acting
        without a user or customer credential.

        - `type: optional "system_actor"`

          default: system_actor

        - `service: optional string or null`

          Name of the automated process that performed the action, when known.

      - `AgentActor object`

        An agent acting under its own identity rather than a user's.

        - `type: optional "agent_actor"`

          default: agent_actor

        - `agent_id: string`

          The agent's ID, such as "cagt_01HX...".

      - `AdminAPIKeyActor object`

        - `type: optional "admin_api_key_actor"`

          default: admin_api_key_actor

        - `admin_api_key_id: string`

        - `ip_address: string`

        - `user_agent: string`

      - `ServiceAccountActor object`

        - `type: optional "service_account_actor"`

          default: service_account_actor

        - `ip_address: string`

        - `service_account_id: string`

        - `user_agent: string`

      - `ScimDirectorySyncActor object`

        - `type: optional "scim_directory_sync_actor"`

          default: scim_directory_sync_actor

        - `directory_id: string`

        - `workos_event_id: string`

        - `idp_connection_type: optional string or null`

      - `FederatedIdentityActor object`

        A federated external workload authenticated via a verified OIDC token.

        Carries the verified issuer, subject, and audience claims from the
        presented JWT.

        - `type: optional "federated_identity_actor"`

          default: federated_identity_actor

        - `issuer: string`

        - `subject: string`

        - `audience: optional array of string`

        - `ip_address: optional string or null`

        - `user_agent: optional string or null`

      - `FederatedActor object`

        An external identity asserted by a trusted provider — a cloud-provider
        gateway or a customer-registered federation issuer — acting without an
        Anthropic-provisioned account or service account.

        - `type: optional "federated_actor"`

          default: federated_actor

        - `provider: Aws or Azure or Gcp or Oidc`

          - `Aws object`

            Asserting party: the AWS account the organization is bound to.

            - `type: optional "aws"`

              default: aws

            - `account_id: string`

            - `signed_principal: string`

              The AWS-signed ARN of the IAM principal that requested the token.

          - `Azure object`

            Asserting party: the Azure subscription the organization is bound to.

            - `type: optional "azure"`

              default: azure

            - `subscription_id: string`

          - `Gcp object`

            Asserting party: the GCP project the organization is bound to.

            - `type: optional "gcp"`

              default: gcp

            - `project_number: string`

          - `Oidc object`

            Asserting party: a customer-registered OIDC federation issuer.

            - `type: optional "oidc"`

              default: oidc

            - `issuer: optional string or null`

              The federation issuer's URL. Null when the presented credential failed verification.

        - `ip_address: optional string or null`

        - `subject: optional string or null`

          The provider's verified identifier for the caller; its form depends on the provider.

        - `user_agent: optional string or null`

      - `AttestedDeviceActor object`

        An attested mobile device authenticated via Apple App Attest.

        - `type: optional "attested_device_actor"`

          default: attested_device_actor

        - `external_client_id: string`

        - `kid_hash: string`

        - `ip_address: optional string or null`

        - `user_agent: optional string or null`

    - `id: optional string`

      Unique identifier for the activity e.g. 'activity_abcd1234'

    - `amount: optional number or null`

      The approved spend limit amount in minor units (e.g. cents).

    - `created_at: optional string`

      When this activity occurred.

      format: date-time

    - `organization_id: optional string or null`

      Organization ID this activity is associated with

    - `organization_uuid: optional string or null`

      Organization UUID where the activity occurred. Null when the activity is not tied to an organization (for example, login and logout events or calls to the Compliance API).

    - `requester_user_id: optional string or null`

      Tagged ID of the member who requested the increase, e.g. "user_01HX...".

    - `spend_limit_id: optional string or null`

      Tagged ID of the member's spend limit that the approval created or updated.

    - `spend_limit_increase_request_id: optional string or null`

      Tagged ID of the spend limit increase request that was approved.

  - `ExtraUsageSpendLimitIncreaseRequestDenied object`

    A usage credit spend limit increase request was denied.

    - `type: optional "extra_usage_spend_limit_increase_request_denied"`

      default: extra_usage_spend_limit_increase_request_denied

    - `actor: APIActor or UserActor or UnauthenticatedUserActor or 9 more`

      - `APIActor object`

        - `type: optional "api_actor"`

          default: api_actor

        - `api_key_id: string`

        - `ip_address: string`

        - `user_agent: string`

      - `UserActor object`

        - `type: optional "user_actor"`

          default: user_actor

        - `email_address: string`

          format: email

        - `ip_address: string`

        - `user_agent: string`

        - `user_id: string`

      - `UnauthenticatedUserActor object`

        - `type: optional "unauthenticated_user_actor"`

          default: unauthenticated_user_actor

        - `ip_address: string`

        - `user_agent: string`

        - `unauthenticated_email_address: optional string or null`

          format: email

      - `AnthropicActor object`

        - `type: optional "anthropic_actor"`

          default: anthropic_actor

        - `email_address: optional string or null`

          format: email

      - `SystemActor object`

        Automated background processing performed by Anthropic systems, acting
        without a user or customer credential.

        - `type: optional "system_actor"`

          default: system_actor

        - `service: optional string or null`

          Name of the automated process that performed the action, when known.

      - `AgentActor object`

        An agent acting under its own identity rather than a user's.

        - `type: optional "agent_actor"`

          default: agent_actor

        - `agent_id: string`

          The agent's ID, such as "cagt_01HX...".

      - `AdminAPIKeyActor object`

        - `type: optional "admin_api_key_actor"`

          default: admin_api_key_actor

        - `admin_api_key_id: string`

        - `ip_address: string`

        - `user_agent: string`

      - `ServiceAccountActor object`

        - `type: optional "service_account_actor"`

          default: service_account_actor

        - `ip_address: string`

        - `service_account_id: string`

        - `user_agent: string`

      - `ScimDirectorySyncActor object`

        - `type: optional "scim_directory_sync_actor"`

          default: scim_directory_sync_actor

        - `directory_id: string`

        - `workos_event_id: string`

        - `idp_connection_type: optional string or null`

      - `FederatedIdentityActor object`

        A federated external workload authenticated via a verified OIDC token.

        Carries the verified issuer, subject, and audience claims from the
        presented JWT.

        - `type: optional "federated_identity_actor"`

          default: federated_identity_actor

        - `issuer: string`

        - `subject: string`

        - `audience: optional array of string`

        - `ip_address: optional string or null`

        - `user_agent: optional string or null`

      - `FederatedActor object`

        An external identity asserted by a trusted provider — a cloud-provider
        gateway or a customer-registered federation issuer — acting without an
        Anthropic-provisioned account or service account.

        - `type: optional "federated_actor"`

          default: federated_actor

        - `provider: Aws or Azure or Gcp or Oidc`

          - `Aws object`

            Asserting party: the AWS account the organization is bound to.

            - `type: optional "aws"`

              default: aws

            - `account_id: string`

            - `signed_principal: string`

              The AWS-signed ARN of the IAM principal that requested the token.

          - `Azure object`

            Asserting party: the Azure subscription the organization is bound to.

            - `type: optional "azure"`

              default: azure

            - `subscription_id: string`

          - `Gcp object`

            Asserting party: the GCP project the organization is bound to.

            - `type: optional "gcp"`

              default: gcp

            - `project_number: string`

          - `Oidc object`

            Asserting party: a customer-registered OIDC federation issuer.

            - `type: optional "oidc"`

              default: oidc

            - `issuer: optional string or null`

              The federation issuer's URL. Null when the presented credential failed verification.

        - `ip_address: optional string or null`

        - `subject: optional string or null`

          The provider's verified identifier for the caller; its form depends on the provider.

        - `user_agent: optional string or null`

      - `AttestedDeviceActor object`

        An attested mobile device authenticated via Apple App Attest.

        - `type: optional "attested_device_actor"`

          default: attested_device_actor

        - `external_client_id: string`

        - `kid_hash: string`

        - `ip_address: optional string or null`

        - `user_agent: optional string or null`

    - `id: optional string`

      Unique identifier for the activity e.g. 'activity_abcd1234'

    - `created_at: optional string`

      When this activity occurred.

      format: date-time

    - `organization_id: optional string or null`

      Organization ID this activity is associated with

    - `organization_uuid: optional string or null`

      Organization UUID where the activity occurred. Null when the activity is not tied to an organization (for example, login and logout events or calls to the Compliance API).

    - `requester_user_id: optional string or null`

      Tagged ID of the member who requested the increase, e.g. "user_01HX...".

    - `spend_limit_increase_request_id: optional string or null`

      Tagged ID of the spend limit increase request that was denied.

  - `ExtraUsageSpendLimitUpdated object`

    Usage credit spend limit was updated.

    - `type: optional "extra_usage_spend_limit_updated"`

      default: extra_usage_spend_limit_updated

    - `actor: APIActor or UserActor or UnauthenticatedUserActor or 9 more`

      - `APIActor object`

        - `type: optional "api_actor"`

          default: api_actor

        - `api_key_id: string`

        - `ip_address: string`

        - `user_agent: string`

      - `UserActor object`

        - `type: optional "user_actor"`

          default: user_actor

        - `email_address: string`

          format: email

        - `ip_address: string`

        - `user_agent: string`

        - `user_id: string`

      - `UnauthenticatedUserActor object`

        - `type: optional "unauthenticated_user_actor"`

          default: unauthenticated_user_actor

        - `ip_address: string`

        - `user_agent: string`

        - `unauthenticated_email_address: optional string or null`

          format: email

      - `AnthropicActor object`

        - `type: optional "anthropic_actor"`

          default: anthropic_actor

        - `email_address: optional string or null`

          format: email

      - `SystemActor object`

        Automated background processing performed by Anthropic systems, acting
        without a user or customer credential.

        - `type: optional "system_actor"`

          default: system_actor

        - `service: optional string or null`

          Name of the automated process that performed the action, when known.

      - `AgentActor object`

        An agent acting under its own identity rather than a user's.

        - `type: optional "agent_actor"`

          default: agent_actor

        - `agent_id: string`

          The agent's ID, such as "cagt_01HX...".

      - `AdminAPIKeyActor object`

        - `type: optional "admin_api_key_actor"`

          default: admin_api_key_actor

        - `admin_api_key_id: string`

        - `ip_address: string`

        - `user_agent: string`

      - `ServiceAccountActor object`

        - `type: optional "service_account_actor"`

          default: service_account_actor

        - `ip_address: string`

        - `service_account_id: string`

        - `user_agent: string`

      - `ScimDirectorySyncActor object`

        - `type: optional "scim_directory_sync_actor"`

          default: scim_directory_sync_actor

        - `directory_id: string`

        - `workos_event_id: string`

        - `idp_connection_type: optional string or null`

      - `FederatedIdentityActor object`

        A federated external workload authenticated via a verified OIDC token.

        Carries the verified issuer, subject, and audience claims from the
        presented JWT.

        - `type: optional "federated_identity_actor"`

          default: federated_identity_actor

        - `issuer: string`

        - `subject: string`

        - `audience: optional array of string`

        - `ip_address: optional string or null`

        - `user_agent: optional string or null`

      - `FederatedActor object`

        An external identity asserted by a trusted provider — a cloud-provider
        gateway or a customer-registered federation issuer — acting without an
        Anthropic-provisioned account or service account.

        - `type: optional "federated_actor"`

          default: federated_actor

        - `provider: Aws or Azure or Gcp or Oidc`

          - `Aws object`

            Asserting party: the AWS account the organization is bound to.

            - `type: optional "aws"`

              default: aws

            - `account_id: string`

            - `signed_principal: string`

              The AWS-signed ARN of the IAM principal that requested the token.

          - `Azure object`

            Asserting party: the Azure subscription the organization is bound to.

            - `type: optional "azure"`

              default: azure

            - `subscription_id: string`

          - `Gcp object`

            Asserting party: the GCP project the organization is bound to.

            - `type: optional "gcp"`

              default: gcp

            - `project_number: string`

          - `Oidc object`

            Asserting party: a customer-registered OIDC federation issuer.

            - `type: optional "oidc"`

              default: oidc

            - `issuer: optional string or null`

              The federation issuer's URL. Null when the presented credential failed verification.

        - `ip_address: optional string or null`

        - `subject: optional string or null`

          The provider's verified identifier for the caller; its form depends on the provider.

        - `user_agent: optional string or null`

      - `AttestedDeviceActor object`

        An attested mobile device authenticated via Apple App Attest.

        - `type: optional "attested_device_actor"`

          default: attested_device_actor

        - `external_client_id: string`

        - `kid_hash: string`

        - `ip_address: optional string or null`

        - `user_agent: optional string or null`

    - `id: optional string`

      Unique identifier for the activity e.g. 'activity_abcd1234'

    - `amount: optional number or null`

      The new monthly credit limit amount in minor units (e.g. cents).

    - `created_at: optional string`

      When this activity occurred.

      format: date-time

    - `is_enabled: optional boolean or null`

      Whether the spend limit is enabled.

    - `limit_type: optional string or null`

      The type of spend limit updated (e.g. organization, seat_tier, member, service, group).

    - `organization_id: optional string or null`

      Organization ID this activity is associated with

    - `organization_uuid: optional string or null`

      Organization UUID where the activity occurred. Null when the activity is not tied to an organization (for example, login and logout events or calls to the Compliance API).

    - `spend_limit_id: optional string or null`

      Tagged ID of the spend limit.

    - `user_id: optional string or null`

      **Deprecated**

      Deprecated. Tagged ID of the admin who performed the action — not the target member. Use `spend_limit_id` to look up the target member.

  - `ClaudeFileDeleted object`

    A file was deleted.

    - `type: optional "claude_file_deleted"`

      default: claude_file_deleted

    - `actor: APIActor or UserActor or UnauthenticatedUserActor or 9 more`

      - `APIActor object`

        - `type: optional "api_actor"`

          default: api_actor

        - `api_key_id: string`

        - `ip_address: string`

        - `user_agent: string`

      - `UserActor object`

        - `type: optional "user_actor"`

          default: user_actor

        - `email_address: string`

          format: email

        - `ip_address: string`

        - `user_agent: string`

        - `user_id: string`

      - `UnauthenticatedUserActor object`

        - `type: optional "unauthenticated_user_actor"`

          default: unauthenticated_user_actor

        - `ip_address: string`

        - `user_agent: string`

        - `unauthenticated_email_address: optional string or null`

          format: email

      - `AnthropicActor object`

        - `type: optional "anthropic_actor"`

          default: anthropic_actor

        - `email_address: optional string or null`

          format: email

      - `SystemActor object`

        Automated background processing performed by Anthropic systems, acting
        without a user or customer credential.

        - `type: optional "system_actor"`

          default: system_actor

        - `service: optional string or null`

          Name of the automated process that performed the action, when known.

      - `AgentActor object`

        An agent acting under its own identity rather than a user's.

        - `type: optional "agent_actor"`

          default: agent_actor

        - `agent_id: string`

          The agent's ID, such as "cagt_01HX...".

      - `AdminAPIKeyActor object`

        - `type: optional "admin_api_key_actor"`

          default: admin_api_key_actor

        - `admin_api_key_id: string`

        - `ip_address: string`

        - `user_agent: string`

      - `ServiceAccountActor object`

        - `type: optional "service_account_actor"`

          default: service_account_actor

        - `ip_address: string`

        - `service_account_id: string`

        - `user_agent: string`

      - `ScimDirectorySyncActor object`

        - `type: optional "scim_directory_sync_actor"`

          default: scim_directory_sync_actor

        - `directory_id: string`

        - `workos_event_id: string`

        - `idp_connection_type: optional string or null`

      - `FederatedIdentityActor object`

        A federated external workload authenticated via a verified OIDC token.

        Carries the verified issuer, subject, and audience claims from the
        presented JWT.

        - `type: optional "federated_identity_actor"`

          default: federated_identity_actor

        - `issuer: string`

        - `subject: string`

        - `audience: optional array of string`

        - `ip_address: optional string or null`

        - `user_agent: optional string or null`

      - `FederatedActor object`

        An external identity asserted by a trusted provider — a cloud-provider
        gateway or a customer-registered federation issuer — acting without an
        Anthropic-provisioned account or service account.

        - `type: optional "federated_actor"`

          default: federated_actor

        - `provider: Aws or Azure or Gcp or Oidc`

          - `Aws object`

            Asserting party: the AWS account the organization is bound to.

            - `type: optional "aws"`

              default: aws

            - `account_id: string`

            - `signed_principal: string`

              The AWS-signed ARN of the IAM principal that requested the token.

          - `Azure object`

            Asserting party: the Azure subscription the organization is bound to.

            - `type: optional "azure"`

              default: azure

            - `subscription_id: string`

          - `Gcp object`

            Asserting party: the GCP project the organization is bound to.

            - `type: optional "gcp"`

              default: gcp

            - `project_number: string`

          - `Oidc object`

            Asserting party: a customer-registered OIDC federation issuer.

            - `type: optional "oidc"`

              default: oidc

            - `issuer: optional string or null`

              The federation issuer's URL. Null when the presented credential failed verification.

        - `ip_address: optional string or null`

        - `subject: optional string or null`

          The provider's verified identifier for the caller; its form depends on the provider.

        - `user_agent: optional string or null`

      - `AttestedDeviceActor object`

        An attested mobile device authenticated via Apple App Attest.

        - `type: optional "attested_device_actor"`

          default: attested_device_actor

        - `external_client_id: string`

        - `kid_hash: string`

        - `ip_address: optional string or null`

        - `user_agent: optional string or null`

    - `claude_file_id: string`

      Tagged ID of the file that was deleted, e.g. "claude_file_01HX...".

    - `id: optional string`

      Unique identifier for the activity e.g. 'activity_abcd1234'

    - `created_at: optional string`

      When this activity occurred.

      format: date-time

    - `organization_id: optional string or null`

      Organization ID this activity is associated with

    - `organization_uuid: optional string or null`

      Organization UUID where the activity occurred. Null when the activity is not tied to an organization (for example, login and logout events or calls to the Compliance API).

    - `filename: optional string or null`

      **Deprecated**

      No longer populated. The name can't be looked up once the file is deleted.

  - `ClaudeFileUploaded object`

    A file was uploaded.

    - `type: optional "claude_file_uploaded"`

      default: claude_file_uploaded

    - `actor: APIActor or UserActor or UnauthenticatedUserActor or 9 more`

      - `APIActor object`

        - `type: optional "api_actor"`

          default: api_actor

        - `api_key_id: string`

        - `ip_address: string`

        - `user_agent: string`

      - `UserActor object`

        - `type: optional "user_actor"`

          default: user_actor

        - `email_address: string`

          format: email

        - `ip_address: string`

        - `user_agent: string`

        - `user_id: string`

      - `UnauthenticatedUserActor object`

        - `type: optional "unauthenticated_user_actor"`

          default: unauthenticated_user_actor

        - `ip_address: string`

        - `user_agent: string`

        - `unauthenticated_email_address: optional string or null`

          format: email

      - `AnthropicActor object`

        - `type: optional "anthropic_actor"`

          default: anthropic_actor

        - `email_address: optional string or null`

          format: email

      - `SystemActor object`

        Automated background processing performed by Anthropic systems, acting
        without a user or customer credential.

        - `type: optional "system_actor"`

          default: system_actor

        - `service: optional string or null`

          Name of the automated process that performed the action, when known.

      - `AgentActor object`

        An agent acting under its own identity rather than a user's.

        - `type: optional "agent_actor"`

          default: agent_actor

        - `agent_id: string`

          The agent's ID, such as "cagt_01HX...".

      - `AdminAPIKeyActor object`

        - `type: optional "admin_api_key_actor"`

          default: admin_api_key_actor

        - `admin_api_key_id: string`

        - `ip_address: string`

        - `user_agent: string`

      - `ServiceAccountActor object`

        - `type: optional "service_account_actor"`

          default: service_account_actor

        - `ip_address: string`

        - `service_account_id: string`

        - `user_agent: string`

      - `ScimDirectorySyncActor object`

        - `type: optional "scim_directory_sync_actor"`

          default: scim_directory_sync_actor

        - `directory_id: string`

        - `workos_event_id: string`

        - `idp_connection_type: optional string or null`

      - `FederatedIdentityActor object`

        A federated external workload authenticated via a verified OIDC token.

        Carries the verified issuer, subject, and audience claims from the
        presented JWT.

        - `type: optional "federated_identity_actor"`

          default: federated_identity_actor

        - `issuer: string`

        - `subject: string`

        - `audience: optional array of string`

        - `ip_address: optional string or null`

        - `user_agent: optional string or null`

      - `FederatedActor object`

        An external identity asserted by a trusted provider — a cloud-provider
        gateway or a customer-registered federation issuer — acting without an
        Anthropic-provisioned account or service account.

        - `type: optional "federated_actor"`

          default: federated_actor

        - `provider: Aws or Azure or Gcp or Oidc`

          - `Aws object`

            Asserting party: the AWS account the organization is bound to.

            - `type: optional "aws"`

              default: aws

            - `account_id: string`

            - `signed_principal: string`

              The AWS-signed ARN of the IAM principal that requested the token.

          - `Azure object`

            Asserting party: the Azure subscription the organization is bound to.

            - `type: optional "azure"`

              default: azure

            - `subscription_id: string`

          - `Gcp object`

            Asserting party: the GCP project the organization is bound to.

            - `type: optional "gcp"`

              default: gcp

            - `project_number: string`

          - `Oidc object`

            Asserting party: a customer-registered OIDC federation issuer.

            - `type: optional "oidc"`

              default: oidc

            - `issuer: optional string or null`

              The federation issuer's URL. Null when the presented credential failed verification.

        - `ip_address: optional string or null`

        - `subject: optional string or null`

          The provider's verified identifier for the caller; its form depends on the provider.

        - `user_agent: optional string or null`

      - `AttestedDeviceActor object`

        An attested mobile device authenticated via Apple App Attest.

        - `type: optional "attested_device_actor"`

          default: attested_device_actor

        - `external_client_id: string`

        - `kid_hash: string`

        - `ip_address: optional string or null`

        - `user_agent: optional string or null`

    - `claude_file_id: string`

      Tagged ID of the file that was uploaded, e.g. "claude_file_01HX...".

    - `id: optional string`

      Unique identifier for the activity e.g. 'activity_abcd1234'

    - `claude_chat_id: optional string or null`

      Chat ID if known at upload time (null for the upload-then-attach flow). To find which chats a file was later attached to, use `GET /v1/compliance/apps/chats/files/{claude_file_id}`.

    - `claude_project_id: optional string or null`

      Project ID if file was uploaded to a project

    - `created_at: optional string`

      When this activity occurred.

      format: date-time

    - `inference_hooks_not_checked_reason: optional "circuit_breaker_tripped" or "failed_open" or "unspecified" or null`

      Why this file was stored with no verdict from the Inference hooks endpoint. Absent when the file was checked. Absence does not prove that a check ran. The field is also absent in shadow mode, when the Inference hooks rollout percentage left the file out, where no check applies to this upload, and on records from before this field existed.

      - `"circuit_breaker_tripped"`

      - `"failed_open"`

      - `"unspecified"`

    - `organization_id: optional string or null`

      Organization ID this activity is associated with

    - `organization_uuid: optional string or null`

      Organization UUID where the activity occurred. Null when the activity is not tied to an organization (for example, login and logout events or calls to the Compliance API).

    - `purview_sensitivity_labels: optional Found or NotApplicable or Unreadable or NotChecked or null`

      The Microsoft Purview sensitivity labels that the file had when it was uploaded. Null or absent when no answer was recorded, for example because Anthropic had not enabled this field for the organization when the file was uploaded. An absent value does not show that the field was off. Only `found` with an empty `labels` means that the file had no label. `found` alone does not mean that the file had one, so a rule that looks for labeled files must test the entries of `labels` and not only `type`. Treat a `type` that you do not recognize as an answer that is not known. The values come from unsigned text inside the file, so they are a signal to alert on and not proof of how the file is classified. They are not encrypted with the organization's customer-managed key, if it has one.

      - `Found object`

        The file's labels were read. If `labels` is empty, every place where a file of this type can store a label was read, and the file has no label other than ones marked disabled or removed.

        - `type: optional "found"`

          default: found

        - `labels: optional array of object`

          The labels that the file applies, in no particular order: at most 16, and no two with the same `label_id` and `entra_tenant_id`. If there is at least one, others may exist, because part of the file could not be read, the file names more than 16, or an ID in it is not a GUID.

          - `label_id: string`

            ID of the label in Microsoft Purview, a lowercase GUID.

          - `entra_tenant_id: optional string or null`

            Directory (tenant) ID of the Microsoft Entra tenant that the label belongs to, a lowercase GUID. Null or absent when the file does not name exactly one tenant for the label, or names something that is not a GUID.

          - `has_protection: optional boolean or null`

            Whether the file says that the label encrypts it. Null or absent when the file does not say.

          - `label_name: optional string or null`

            The name that the file gives the label, at most 256 characters. Returned only in file metadata and on the files of chat messages, not in the Activity Feed. It can differ from the label's display name in Microsoft Purview, so use `label_id` to look that up. Null or absent when no name was recorded, for example because the file stores no usable name or was uploaded before Anthropic began recording names.

          - `set_at: optional string or null`

            When the file says the label was applied, in UTC and whole seconds. Null or absent when it gives no time that can be read.

            format: date-time

      - `NotApplicable object`

        Labels are not read from files of this type, whether or not such a file could hold one.

        - `type: optional "not_applicable"`

          default: not_applicable

      - `Unreadable object`

        No label could be read because of the file itself, for example because it is damaged or in an older Office format such as .doc.

        - `type: optional "unreadable"`

          default: unreadable

      - `NotChecked object`

        The read was not made or not completed for a reason that has nothing to do with the file's content, such as a timeout.

        - `type: optional "not_checked"`

          default: not_checked

    - `filename: optional string or null`

      **Deprecated**

      No longer populated: the feed carries the object id; resolve the name via the Compliance API.

  - `GheConfigurationCreated object`

    Admin created a GHE configuration.

    - `type: optional "ghe_configuration_created"`

      default: ghe_configuration_created

    - `actor: APIActor or UserActor or UnauthenticatedUserActor or 9 more`

      - `APIActor object`

        - `type: optional "api_actor"`

          default: api_actor

        - `api_key_id: string`

        - `ip_address: string`

        - `user_agent: string`

      - `UserActor object`

        - `type: optional "user_actor"`

          default: user_actor

        - `email_address: string`

          format: email

        - `ip_address: string`

        - `user_agent: string`

        - `user_id: string`

      - `UnauthenticatedUserActor object`

        - `type: optional "unauthenticated_user_actor"`

          default: unauthenticated_user_actor

        - `ip_address: string`

        - `user_agent: string`

        - `unauthenticated_email_address: optional string or null`

          format: email

      - `AnthropicActor object`

        - `type: optional "anthropic_actor"`

          default: anthropic_actor

        - `email_address: optional string or null`

          format: email

      - `SystemActor object`

        Automated background processing performed by Anthropic systems, acting
        without a user or customer credential.

        - `type: optional "system_actor"`

          default: system_actor

        - `service: optional string or null`

          Name of the automated process that performed the action, when known.

      - `AgentActor object`

        An agent acting under its own identity rather than a user's.

        - `type: optional "agent_actor"`

          default: agent_actor

        - `agent_id: string`

          The agent's ID, such as "cagt_01HX...".

      - `AdminAPIKeyActor object`

        - `type: optional "admin_api_key_actor"`

          default: admin_api_key_actor

        - `admin_api_key_id: string`

        - `ip_address: string`

        - `user_agent: string`

      - `ServiceAccountActor object`

        - `type: optional "service_account_actor"`

          default: service_account_actor

        - `ip_address: string`

        - `service_account_id: string`

        - `user_agent: string`

      - `ScimDirectorySyncActor object`

        - `type: optional "scim_directory_sync_actor"`

          default: scim_directory_sync_actor

        - `directory_id: string`

        - `workos_event_id: string`

        - `idp_connection_type: optional string or null`

      - `FederatedIdentityActor object`

        A federated external workload authenticated via a verified OIDC token.

        Carries the verified issuer, subject, and audience claims from the
        presented JWT.

        - `type: optional "federated_identity_actor"`

          default: federated_identity_actor

        - `issuer: string`

        - `subject: string`

        - `audience: optional array of string`

        - `ip_address: optional string or null`

        - `user_agent: optional string or null`

      - `FederatedActor object`

        An external identity asserted by a trusted provider — a cloud-provider
        gateway or a customer-registered federation issuer — acting without an
        Anthropic-provisioned account or service account.

        - `type: optional "federated_actor"`

          default: federated_actor

        - `provider: Aws or Azure or Gcp or Oidc`

          - `Aws object`

            Asserting party: the AWS account the organization is bound to.

            - `type: optional "aws"`

              default: aws

            - `account_id: string`

            - `signed_principal: string`

              The AWS-signed ARN of the IAM principal that requested the token.

          - `Azure object`

            Asserting party: the Azure subscription the organization is bound to.

            - `type: optional "azure"`

              default: azure

            - `subscription_id: string`

          - `Gcp object`

            Asserting party: the GCP project the organization is bound to.

            - `type: optional "gcp"`

              default: gcp

            - `project_number: string`

          - `Oidc object`

            Asserting party: a customer-registered OIDC federation issuer.

            - `type: optional "oidc"`

              default: oidc

            - `issuer: optional string or null`

              The federation issuer's URL. Null when the presented credential failed verification.

        - `ip_address: optional string or null`

        - `subject: optional string or null`

          The provider's verified identifier for the caller; its form depends on the provider.

        - `user_agent: optional string or null`

      - `AttestedDeviceActor object`

        An attested mobile device authenticated via Apple App Attest.

        - `type: optional "attested_device_actor"`

          default: attested_device_actor

        - `external_client_id: string`

        - `kid_hash: string`

        - `ip_address: optional string or null`

        - `user_agent: optional string or null`

    - `ghe_configuration_id: string`

      ID of the GHE configuration

    - `id: optional string`

      Unique identifier for the activity e.g. 'activity_abcd1234'

    - `created_at: optional string`

      When this activity occurred.

      format: date-time

    - `display_name: optional string or null`

      Display name given to the configuration

    - `hostname: optional string or null`

      Hostname of the GitHub Enterprise instance

    - `organization_id: optional string or null`

      Organization ID this activity is associated with

    - `organization_uuid: optional string or null`

      Organization UUID where the activity occurred. Null when the activity is not tied to an organization (for example, login and logout events or calls to the Compliance API).

    - `port: optional number or null`

      Custom port, if not the HTTPS default

  - `GheConfigurationDeleted object`

    Admin deleted a GHE configuration.

    - `type: optional "ghe_configuration_deleted"`

      default: ghe_configuration_deleted

    - `actor: APIActor or UserActor or UnauthenticatedUserActor or 9 more`

      - `APIActor object`

        - `type: optional "api_actor"`

          default: api_actor

        - `api_key_id: string`

        - `ip_address: string`

        - `user_agent: string`

      - `UserActor object`

        - `type: optional "user_actor"`

          default: user_actor

        - `email_address: string`

          format: email

        - `ip_address: string`

        - `user_agent: string`

        - `user_id: string`

      - `UnauthenticatedUserActor object`

        - `type: optional "unauthenticated_user_actor"`

          default: unauthenticated_user_actor

        - `ip_address: string`

        - `user_agent: string`

        - `unauthenticated_email_address: optional string or null`

          format: email

      - `AnthropicActor object`

        - `type: optional "anthropic_actor"`

          default: anthropic_actor

        - `email_address: optional string or null`

          format: email

      - `SystemActor object`

        Automated background processing performed by Anthropic systems, acting
        without a user or customer credential.

        - `type: optional "system_actor"`

          default: system_actor

        - `service: optional string or null`

          Name of the automated process that performed the action, when known.

      - `AgentActor object`

        An agent acting under its own identity rather than a user's.

        - `type: optional "agent_actor"`

          default: agent_actor

        - `agent_id: string`

          The agent's ID, such as "cagt_01HX...".

      - `AdminAPIKeyActor object`

        - `type: optional "admin_api_key_actor"`

          default: admin_api_key_actor

        - `admin_api_key_id: string`

        - `ip_address: string`

        - `user_agent: string`

      - `ServiceAccountActor object`

        - `type: optional "service_account_actor"`

          default: service_account_actor

        - `ip_address: string`

        - `service_account_id: string`

        - `user_agent: string`

      - `ScimDirectorySyncActor object`

        - `type: optional "scim_directory_sync_actor"`

          default: scim_directory_sync_actor

        - `directory_id: string`

        - `workos_event_id: string`

        - `idp_connection_type: optional string or null`

      - `FederatedIdentityActor object`

        A federated external workload authenticated via a verified OIDC token.

        Carries the verified issuer, subject, and audience claims from the
        presented JWT.

        - `type: optional "federated_identity_actor"`

          default: federated_identity_actor

        - `issuer: string`

        - `subject: string`

        - `audience: optional array of string`

        - `ip_address: optional string or null`

        - `user_agent: optional string or null`

      - `FederatedActor object`

        An external identity asserted by a trusted provider — a cloud-provider
        gateway or a customer-registered federation issuer — acting without an
        Anthropic-provisioned account or service account.

        - `type: optional "federated_actor"`

          default: federated_actor

        - `provider: Aws or Azure or Gcp or Oidc`

          - `Aws object`

            Asserting party: the AWS account the organization is bound to.

            - `type: optional "aws"`

              default: aws

            - `account_id: string`

            - `signed_principal: string`

              The AWS-signed ARN of the IAM principal that requested the token.

          - `Azure object`

            Asserting party: the Azure subscription the organization is bound to.

            - `type: optional "azure"`

              default: azure

            - `subscription_id: string`

          - `Gcp object`

            Asserting party: the GCP project the organization is bound to.

            - `type: optional "gcp"`

              default: gcp

            - `project_number: string`

          - `Oidc object`

            Asserting party: a customer-registered OIDC federation issuer.

            - `type: optional "oidc"`

              default: oidc

            - `issuer: optional string or null`

              The federation issuer's URL. Null when the presented credential failed verification.

        - `ip_address: optional string or null`

        - `subject: optional string or null`

          The provider's verified identifier for the caller; its form depends on the provider.

        - `user_agent: optional string or null`

      - `AttestedDeviceActor object`

        An attested mobile device authenticated via Apple App Attest.

        - `type: optional "attested_device_actor"`

          default: attested_device_actor

        - `external_client_id: string`

        - `kid_hash: string`

        - `ip_address: optional string or null`

        - `user_agent: optional string or null`

    - `ghe_configuration_id: string`

      ID of the GHE configuration

    - `id: optional string`

      Unique identifier for the activity e.g. 'activity_abcd1234'

    - `created_at: optional string`

      When this activity occurred.

      format: date-time

    - `display_name: optional string or null`

      Display name the configuration had when deleted

    - `hostname: optional string or null`

      Hostname of the GitHub Enterprise instance

    - `organization_id: optional string or null`

      Organization ID this activity is associated with

    - `organization_uuid: optional string or null`

      Organization UUID where the activity occurred. Null when the activity is not tied to an organization (for example, login and logout events or calls to the Compliance API).

    - `port: optional number or null`

      Custom port, if not the HTTPS default

  - `GheConfigurationUpdated object`

    Admin updated a GHE configuration. Previous/new field pairs are recorded only for settings that changed in the update; secret credentials are never recorded, only whether they were replaced.

    - `type: optional "ghe_configuration_updated"`

      default: ghe_configuration_updated

    - `actor: APIActor or UserActor or UnauthenticatedUserActor or 9 more`

      - `APIActor object`

        - `type: optional "api_actor"`

          default: api_actor

        - `api_key_id: string`

        - `ip_address: string`

        - `user_agent: string`

      - `UserActor object`

        - `type: optional "user_actor"`

          default: user_actor

        - `email_address: string`

          format: email

        - `ip_address: string`

        - `user_agent: string`

        - `user_id: string`

      - `UnauthenticatedUserActor object`

        - `type: optional "unauthenticated_user_actor"`

          default: unauthenticated_user_actor

        - `ip_address: string`

        - `user_agent: string`

        - `unauthenticated_email_address: optional string or null`

          format: email

      - `AnthropicActor object`

        - `type: optional "anthropic_actor"`

          default: anthropic_actor

        - `email_address: optional string or null`

          format: email

      - `SystemActor object`

        Automated background processing performed by Anthropic systems, acting
        without a user or customer credential.

        - `type: optional "system_actor"`

          default: system_actor

        - `service: optional string or null`

          Name of the automated process that performed the action, when known.

      - `AgentActor object`

        An agent acting under its own identity rather than a user's.

        - `type: optional "agent_actor"`

          default: agent_actor

        - `agent_id: string`

          The agent's ID, such as "cagt_01HX...".

      - `AdminAPIKeyActor object`

        - `type: optional "admin_api_key_actor"`

          default: admin_api_key_actor

        - `admin_api_key_id: string`

        - `ip_address: string`

        - `user_agent: string`

      - `ServiceAccountActor object`

        - `type: optional "service_account_actor"`

          default: service_account_actor

        - `ip_address: string`

        - `service_account_id: string`

        - `user_agent: string`

      - `ScimDirectorySyncActor object`

        - `type: optional "scim_directory_sync_actor"`

          default: scim_directory_sync_actor

        - `directory_id: string`

        - `workos_event_id: string`

        - `idp_connection_type: optional string or null`

      - `FederatedIdentityActor object`

        A federated external workload authenticated via a verified OIDC token.

        Carries the verified issuer, subject, and audience claims from the
        presented JWT.

        - `type: optional "federated_identity_actor"`

          default: federated_identity_actor

        - `issuer: string`

        - `subject: string`

        - `audience: optional array of string`

        - `ip_address: optional string or null`

        - `user_agent: optional string or null`

      - `FederatedActor object`

        An external identity asserted by a trusted provider — a cloud-provider
        gateway or a customer-registered federation issuer — acting without an
        Anthropic-provisioned account or service account.

        - `type: optional "federated_actor"`

          default: federated_actor

        - `provider: Aws or Azure or Gcp or Oidc`

          - `Aws object`

            Asserting party: the AWS account the organization is bound to.

            - `type: optional "aws"`

              default: aws

            - `account_id: string`

            - `signed_principal: string`

              The AWS-signed ARN of the IAM principal that requested the token.

          - `Azure object`

            Asserting party: the Azure subscription the organization is bound to.

            - `type: optional "azure"`

              default: azure

            - `subscription_id: string`

          - `Gcp object`

            Asserting party: the GCP project the organization is bound to.

            - `type: optional "gcp"`

              default: gcp

            - `project_number: string`

          - `Oidc object`

            Asserting party: a customer-registered OIDC federation issuer.

            - `type: optional "oidc"`

              default: oidc

            - `issuer: optional string or null`

              The federation issuer's URL. Null when the presented credential failed verification.

        - `ip_address: optional string or null`

        - `subject: optional string or null`

          The provider's verified identifier for the caller; its form depends on the provider.

        - `user_agent: optional string or null`

      - `AttestedDeviceActor object`

        An attested mobile device authenticated via Apple App Attest.

        - `type: optional "attested_device_actor"`

          default: attested_device_actor

        - `external_client_id: string`

        - `kid_hash: string`

        - `ip_address: optional string or null`

        - `user_agent: optional string or null`

    - `ghe_configuration_id: string`

      ID of the GHE configuration

    - `id: optional string`

      Unique identifier for the activity e.g. 'activity_abcd1234'

    - `created_at: optional string`

      When this activity occurred.

      format: date-time

    - `custom_ca_certificate_updated: optional boolean or null`

      Whether the custom CA certificate was replaced in this update

    - `display_name: optional string or null`

      New display name, when it changed

    - `github_app_client_id: optional string or null`

      New GitHub App client ID, when it changed

    - `github_app_client_secret_updated: optional boolean or null`

      Whether the GitHub App client secret was replaced in this update

    - `github_app_id: optional number or null`

      New GitHub App ID, when it changed

    - `github_app_private_key_updated: optional boolean or null`

      Whether the GitHub App private key was replaced in this update

    - `hostname: optional string or null`

      Hostname of the GitHub Enterprise instance (immutable; included for context)

    - `is_active: optional boolean or null`

      New active state, when it changed

    - `organization_id: optional string or null`

      Organization ID this activity is associated with

    - `organization_uuid: optional string or null`

      Organization UUID where the activity occurred. Null when the activity is not tied to an organization (for example, login and logout events or calls to the Compliance API).

    - `port: optional number or null`

      New port, when it changed

    - `previous_display_name: optional string or null`

      Display name before the change, when it changed

    - `previous_github_app_client_id: optional string or null`

      GitHub App client ID before the change, when it changed

    - `previous_github_app_id: optional number or null`

      GitHub App ID before the change, when it changed

    - `previous_is_active: optional boolean or null`

      Active state before the change, when it changed

    - `previous_port: optional number or null`

      Port before the change, when it changed

    - `read_replica_hostnames_updated: optional boolean or null`

      Whether the read replica hostnames were replaced in this update

    - `webhook_secret_updated: optional boolean or null`

      Whether the webhook secret was replaced in this update

  - `GheUserConnected object`

    User connected to a GHE instance.

    - `type: optional "ghe_user_connected"`

      default: ghe_user_connected

    - `actor: APIActor or UserActor or UnauthenticatedUserActor or 9 more`

      - `APIActor object`

        - `type: optional "api_actor"`

          default: api_actor

        - `api_key_id: string`

        - `ip_address: string`

        - `user_agent: string`

      - `UserActor object`

        - `type: optional "user_actor"`

          default: user_actor

        - `email_address: string`

          format: email

        - `ip_address: string`

        - `user_agent: string`

        - `user_id: string`

      - `UnauthenticatedUserActor object`

        - `type: optional "unauthenticated_user_actor"`

          default: unauthenticated_user_actor

        - `ip_address: string`

        - `user_agent: string`

        - `unauthenticated_email_address: optional string or null`

          format: email

      - `AnthropicActor object`

        - `type: optional "anthropic_actor"`

          default: anthropic_actor

        - `email_address: optional string or null`

          format: email

      - `SystemActor object`

        Automated background processing performed by Anthropic systems, acting
        without a user or customer credential.

        - `type: optional "system_actor"`

          default: system_actor

        - `service: optional string or null`

          Name of the automated process that performed the action, when known.

      - `AgentActor object`

        An agent acting under its own identity rather than a user's.

        - `type: optional "agent_actor"`

          default: agent_actor

        - `agent_id: string`

          The agent's ID, such as "cagt_01HX...".

      - `AdminAPIKeyActor object`

        - `type: optional "admin_api_key_actor"`

          default: admin_api_key_actor

        - `admin_api_key_id: string`

        - `ip_address: string`

        - `user_agent: string`

      - `ServiceAccountActor object`

        - `type: optional "service_account_actor"`

          default: service_account_actor

        - `ip_address: string`

        - `service_account_id: string`

        - `user_agent: string`

      - `ScimDirectorySyncActor object`

        - `type: optional "scim_directory_sync_actor"`

          default: scim_directory_sync_actor

        - `directory_id: string`

        - `workos_event_id: string`

        - `idp_connection_type: optional string or null`

      - `FederatedIdentityActor object`

        A federated external workload authenticated via a verified OIDC token.

        Carries the verified issuer, subject, and audience claims from the
        presented JWT.

        - `type: optional "federated_identity_actor"`

          default: federated_identity_actor

        - `issuer: string`

        - `subject: string`

        - `audience: optional array of string`

        - `ip_address: optional string or null`

        - `user_agent: optional string or null`

      - `FederatedActor object`

        An external identity asserted by a trusted provider — a cloud-provider
        gateway or a customer-registered federation issuer — acting without an
        Anthropic-provisioned account or service account.

        - `type: optional "federated_actor"`

          default: federated_actor

        - `provider: Aws or Azure or Gcp or Oidc`

          - `Aws object`

            Asserting party: the AWS account the organization is bound to.

            - `type: optional "aws"`

              default: aws

            - `account_id: string`

            - `signed_principal: string`

              The AWS-signed ARN of the IAM principal that requested the token.

          - `Azure object`

            Asserting party: the Azure subscription the organization is bound to.

            - `type: optional "azure"`

              default: azure

            - `subscription_id: string`

          - `Gcp object`

            Asserting party: the GCP project the organization is bound to.

            - `type: optional "gcp"`

              default: gcp

            - `project_number: string`

          - `Oidc object`

            Asserting party: a customer-registered OIDC federation issuer.

            - `type: optional "oidc"`

              default: oidc

            - `issuer: optional string or null`

              The federation issuer's URL. Null when the presented credential failed verification.

        - `ip_address: optional string or null`

        - `subject: optional string or null`

          The provider's verified identifier for the caller; its form depends on the provider.

        - `user_agent: optional string or null`

      - `AttestedDeviceActor object`

        An attested mobile device authenticated via Apple App Attest.

        - `type: optional "attested_device_actor"`

          default: attested_device_actor

        - `external_client_id: string`

        - `kid_hash: string`

        - `ip_address: optional string or null`

        - `user_agent: optional string or null`

    - `id: optional string`

      Unique identifier for the activity e.g. 'activity_abcd1234'

    - `created_at: optional string`

      When this activity occurred.

      format: date-time

    - `ghe_configuration_id: optional string or null`

      ID of the GHE configuration

    - `organization_id: optional string or null`

      Organization ID this activity is associated with

    - `organization_uuid: optional string or null`

      Organization UUID where the activity occurred. Null when the activity is not tied to an organization (for example, login and logout events or calls to the Compliance API).

  - `GheUserDisconnected object`

    User disconnected from a GHE instance.

    - `type: optional "ghe_user_disconnected"`

      default: ghe_user_disconnected

    - `actor: APIActor or UserActor or UnauthenticatedUserActor or 9 more`

      - `APIActor object`

        - `type: optional "api_actor"`

          default: api_actor

        - `api_key_id: string`

        - `ip_address: string`

        - `user_agent: string`

      - `UserActor object`

        - `type: optional "user_actor"`

          default: user_actor

        - `email_address: string`

          format: email

        - `ip_address: string`

        - `user_agent: string`

        - `user_id: string`

      - `UnauthenticatedUserActor object`

        - `type: optional "unauthenticated_user_actor"`

          default: unauthenticated_user_actor

        - `ip_address: string`

        - `user_agent: string`

        - `unauthenticated_email_address: optional string or null`

          format: email

      - `AnthropicActor object`

        - `type: optional "anthropic_actor"`

          default: anthropic_actor

        - `email_address: optional string or null`

          format: email

      - `SystemActor object`

        Automated background processing performed by Anthropic systems, acting
        without a user or customer credential.

        - `type: optional "system_actor"`

          default: system_actor

        - `service: optional string or null`

          Name of the automated process that performed the action, when known.

      - `AgentActor object`

        An agent acting under its own identity rather than a user's.

        - `type: optional "agent_actor"`

          default: agent_actor

        - `agent_id: string`

          The agent's ID, such as "cagt_01HX...".

      - `AdminAPIKeyActor object`

        - `type: optional "admin_api_key_actor"`

          default: admin_api_key_actor

        - `admin_api_key_id: string`

        - `ip_address: string`

        - `user_agent: string`

      - `ServiceAccountActor object`

        - `type: optional "service_account_actor"`

          default: service_account_actor

        - `ip_address: string`

        - `service_account_id: string`

        - `user_agent: string`

      - `ScimDirectorySyncActor object`

        - `type: optional "scim_directory_sync_actor"`

          default: scim_directory_sync_actor

        - `directory_id: string`

        - `workos_event_id: string`

        - `idp_connection_type: optional string or null`

      - `FederatedIdentityActor object`

        A federated external workload authenticated via a verified OIDC token.

        Carries the verified issuer, subject, and audience claims from the
        presented JWT.

        - `type: optional "federated_identity_actor"`

          default: federated_identity_actor

        - `issuer: string`

        - `subject: string`

        - `audience: optional array of string`

        - `ip_address: optional string or null`

        - `user_agent: optional string or null`

      - `FederatedActor object`

        An external identity asserted by a trusted provider — a cloud-provider
        gateway or a customer-registered federation issuer — acting without an
        Anthropic-provisioned account or service account.

        - `type: optional "federated_actor"`

          default: federated_actor

        - `provider: Aws or Azure or Gcp or Oidc`

          - `Aws object`

            Asserting party: the AWS account the organization is bound to.

            - `type: optional "aws"`

              default: aws

            - `account_id: string`

            - `signed_principal: string`

              The AWS-signed ARN of the IAM principal that requested the token.

          - `Azure object`

            Asserting party: the Azure subscription the organization is bound to.

            - `type: optional "azure"`

              default: azure

            - `subscription_id: string`

          - `Gcp object`

            Asserting party: the GCP project the organization is bound to.

            - `type: optional "gcp"`

              default: gcp

            - `project_number: string`

          - `Oidc object`

            Asserting party: a customer-registered OIDC federation issuer.

            - `type: optional "oidc"`

              default: oidc

            - `issuer: optional string or null`

              The federation issuer's URL. Null when the presented credential failed verification.

        - `ip_address: optional string or null`

        - `subject: optional string or null`

          The provider's verified identifier for the caller; its form depends on the provider.

        - `user_agent: optional string or null`

      - `AttestedDeviceActor object`

        An attested mobile device authenticated via Apple App Attest.

        - `type: optional "attested_device_actor"`

          default: attested_device_actor

        - `external_client_id: string`

        - `kid_hash: string`

        - `ip_address: optional string or null`

        - `user_agent: optional string or null`

    - `id: optional string`

      Unique identifier for the activity e.g. 'activity_abcd1234'

    - `created_at: optional string`

      When this activity occurred.

      format: date-time

    - `ghe_configuration_id: optional string or null`

      ID of the GHE configuration

    - `organization_id: optional string or null`

      Organization ID this activity is associated with

    - `organization_uuid: optional string or null`

      Organization UUID where the activity occurred. Null when the activity is not tied to an organization (for example, login and logout events or calls to the Compliance API).

  - `GheWebhookSignatureInvalid object`

    Webhook signature validation failed.

    - `type: optional "ghe_webhook_signature_invalid"`

      default: ghe_webhook_signature_invalid

    - `actor: APIActor or UserActor or UnauthenticatedUserActor or 9 more`

      - `APIActor object`

        - `type: optional "api_actor"`

          default: api_actor

        - `api_key_id: string`

        - `ip_address: string`

        - `user_agent: string`

      - `UserActor object`

        - `type: optional "user_actor"`

          default: user_actor

        - `email_address: string`

          format: email

        - `ip_address: string`

        - `user_agent: string`

        - `user_id: string`

      - `UnauthenticatedUserActor object`

        - `type: optional "unauthenticated_user_actor"`

          default: unauthenticated_user_actor

        - `ip_address: string`

        - `user_agent: string`

        - `unauthenticated_email_address: optional string or null`

          format: email

      - `AnthropicActor object`

        - `type: optional "anthropic_actor"`

          default: anthropic_actor

        - `email_address: optional string or null`

          format: email

      - `SystemActor object`

        Automated background processing performed by Anthropic systems, acting
        without a user or customer credential.

        - `type: optional "system_actor"`

          default: system_actor

        - `service: optional string or null`

          Name of the automated process that performed the action, when known.

      - `AgentActor object`

        An agent acting under its own identity rather than a user's.

        - `type: optional "agent_actor"`

          default: agent_actor

        - `agent_id: string`

          The agent's ID, such as "cagt_01HX...".

      - `AdminAPIKeyActor object`

        - `type: optional "admin_api_key_actor"`

          default: admin_api_key_actor

        - `admin_api_key_id: string`

        - `ip_address: string`

        - `user_agent: string`

      - `ServiceAccountActor object`

        - `type: optional "service_account_actor"`

          default: service_account_actor

        - `ip_address: string`

        - `service_account_id: string`

        - `user_agent: string`

      - `ScimDirectorySyncActor object`

        - `type: optional "scim_directory_sync_actor"`

          default: scim_directory_sync_actor

        - `directory_id: string`

        - `workos_event_id: string`

        - `idp_connection_type: optional string or null`

      - `FederatedIdentityActor object`

        A federated external workload authenticated via a verified OIDC token.

        Carries the verified issuer, subject, and audience claims from the
        presented JWT.

        - `type: optional "federated_identity_actor"`

          default: federated_identity_actor

        - `issuer: string`

        - `subject: string`

        - `audience: optional array of string`

        - `ip_address: optional string or null`

        - `user_agent: optional string or null`

      - `FederatedActor object`

        An external identity asserted by a trusted provider — a cloud-provider
        gateway or a customer-registered federation issuer — acting without an
        Anthropic-provisioned account or service account.

        - `type: optional "federated_actor"`

          default: federated_actor

        - `provider: Aws or Azure or Gcp or Oidc`

          - `Aws object`

            Asserting party: the AWS account the organization is bound to.

            - `type: optional "aws"`

              default: aws

            - `account_id: string`

            - `signed_principal: string`

              The AWS-signed ARN of the IAM principal that requested the token.

          - `Azure object`

            Asserting party: the Azure subscription the organization is bound to.

            - `type: optional "azure"`

              default: azure

            - `subscription_id: string`

          - `Gcp object`

            Asserting party: the GCP project the organization is bound to.

            - `type: optional "gcp"`

              default: gcp

            - `project_number: string`

          - `Oidc object`

            Asserting party: a customer-registered OIDC federation issuer.

            - `type: optional "oidc"`

              default: oidc

            - `issuer: optional string or null`

              The federation issuer's URL. Null when the presented credential failed verification.

        - `ip_address: optional string or null`

        - `subject: optional string or null`

          The provider's verified identifier for the caller; its form depends on the provider.

        - `user_agent: optional string or null`

      - `AttestedDeviceActor object`

        An attested mobile device authenticated via Apple App Attest.

        - `type: optional "attested_device_actor"`

          default: attested_device_actor

        - `external_client_id: string`

        - `kid_hash: string`

        - `ip_address: optional string or null`

        - `user_agent: optional string or null`

    - `ghe_configuration_id: string`

      ID of the GHE configuration

    - `id: optional string`

      Unique identifier for the activity e.g. 'activity_abcd1234'

    - `created_at: optional string`

      When this activity occurred.

      format: date-time

    - `organization_id: optional string or null`

      Organization ID this activity is associated with

    - `organization_uuid: optional string or null`

      Organization UUID where the activity occurred. Null when the activity is not tied to an organization (for example, login and logout events or calls to the Compliance API).

  - `ClaudeGitHubIntegrationCreated object`

    A GitHub integration was enabled for the organization.

    - `type: optional "claude_github_integration_created"`

      default: claude_github_integration_created

    - `actor: APIActor or UserActor or UnauthenticatedUserActor or 9 more`

      - `APIActor object`

        - `type: optional "api_actor"`

          default: api_actor

        - `api_key_id: string`

        - `ip_address: string`

        - `user_agent: string`

      - `UserActor object`

        - `type: optional "user_actor"`

          default: user_actor

        - `email_address: string`

          format: email

        - `ip_address: string`

        - `user_agent: string`

        - `user_id: string`

      - `UnauthenticatedUserActor object`

        - `type: optional "unauthenticated_user_actor"`

          default: unauthenticated_user_actor

        - `ip_address: string`

        - `user_agent: string`

        - `unauthenticated_email_address: optional string or null`

          format: email

      - `AnthropicActor object`

        - `type: optional "anthropic_actor"`

          default: anthropic_actor

        - `email_address: optional string or null`

          format: email

      - `SystemActor object`

        Automated background processing performed by Anthropic systems, acting
        without a user or customer credential.

        - `type: optional "system_actor"`

          default: system_actor

        - `service: optional string or null`

          Name of the automated process that performed the action, when known.

      - `AgentActor object`

        An agent acting under its own identity rather than a user's.

        - `type: optional "agent_actor"`

          default: agent_actor

        - `agent_id: string`

          The agent's ID, such as "cagt_01HX...".

      - `AdminAPIKeyActor object`

        - `type: optional "admin_api_key_actor"`

          default: admin_api_key_actor

        - `admin_api_key_id: string`

        - `ip_address: string`

        - `user_agent: string`

      - `ServiceAccountActor object`

        - `type: optional "service_account_actor"`

          default: service_account_actor

        - `ip_address: string`

        - `service_account_id: string`

        - `user_agent: string`

      - `ScimDirectorySyncActor object`

        - `type: optional "scim_directory_sync_actor"`

          default: scim_directory_sync_actor

        - `directory_id: string`

        - `workos_event_id: string`

        - `idp_connection_type: optional string or null`

      - `FederatedIdentityActor object`

        A federated external workload authenticated via a verified OIDC token.

        Carries the verified issuer, subject, and audience claims from the
        presented JWT.

        - `type: optional "federated_identity_actor"`

          default: federated_identity_actor

        - `issuer: string`

        - `subject: string`

        - `audience: optional array of string`

        - `ip_address: optional string or null`

        - `user_agent: optional string or null`

      - `FederatedActor object`

        An external identity asserted by a trusted provider — a cloud-provider
        gateway or a customer-registered federation issuer — acting without an
        Anthropic-provisioned account or service account.

        - `type: optional "federated_actor"`

          default: federated_actor

        - `provider: Aws or Azure or Gcp or Oidc`

          - `Aws object`

            Asserting party: the AWS account the organization is bound to.

            - `type: optional "aws"`

              default: aws

            - `account_id: string`

            - `signed_principal: string`

              The AWS-signed ARN of the IAM principal that requested the token.

          - `Azure object`

            Asserting party: the Azure subscription the organization is bound to.

            - `type: optional "azure"`

              default: azure

            - `subscription_id: string`

          - `Gcp object`

            Asserting party: the GCP project the organization is bound to.

            - `type: optional "gcp"`

              default: gcp

            - `project_number: string`

          - `Oidc object`

            Asserting party: a customer-registered OIDC federation issuer.

            - `type: optional "oidc"`

              default: oidc

            - `issuer: optional string or null`

              The federation issuer's URL. Null when the presented credential failed verification.

        - `ip_address: optional string or null`

        - `subject: optional string or null`

          The provider's verified identifier for the caller; its form depends on the provider.

        - `user_agent: optional string or null`

      - `AttestedDeviceActor object`

        An attested mobile device authenticated via Apple App Attest.

        - `type: optional "attested_device_actor"`

          default: attested_device_actor

        - `external_client_id: string`

        - `kid_hash: string`

        - `ip_address: optional string or null`

        - `user_agent: optional string or null`

    - `integration_id: string`

      Tagged ID of the GitHub integration, e.g. "claude_sync_source_01HX...".

    - `id: optional string`

      Unique identifier for the activity e.g. 'activity_abcd1234'

    - `attestations: optional array of object`

      Legal attestations given with this change, such as "safe_for_phi"; empty when the request carried none.

      - `type: string`

        Attestation type, such as "safe_for_phi" (acceptance of the HIPAA notice shown for the change).

      - `content_hash: string`

        Digest of the legal text that was accepted, identifying its version, as the actor's client reported it (not verified against a known document).

    - `created_at: optional string`

      When this activity occurred.

      format: date-time

    - `enabled: optional boolean or null`

      Whether the integration is enabled after this change.

    - `organization_id: optional string or null`

      Organization ID this activity is associated with

    - `organization_name: optional string or null`

      Name of the GitHub organization the integration is connected to, when known.

    - `organization_uuid: optional string or null`

      Organization UUID where the activity occurred. Null when the activity is not tied to an organization (for example, login and logout events or calls to the Compliance API).

    - `previous_enabled: optional boolean or null`

      Whether the integration was enabled before this change; null when the integration had never been configured.

    - `repository_name: optional string or null`

      Name of the GitHub repository the integration is connected to, when known.

  - `ClaudeGitHubIntegrationDeleted object`

    A GitHub integration was disabled for the organization.

    - `type: optional "claude_github_integration_deleted"`

      default: claude_github_integration_deleted

    - `actor: APIActor or UserActor or UnauthenticatedUserActor or 9 more`

      - `APIActor object`

        - `type: optional "api_actor"`

          default: api_actor

        - `api_key_id: string`

        - `ip_address: string`

        - `user_agent: string`

      - `UserActor object`

        - `type: optional "user_actor"`

          default: user_actor

        - `email_address: string`

          format: email

        - `ip_address: string`

        - `user_agent: string`

        - `user_id: string`

      - `UnauthenticatedUserActor object`

        - `type: optional "unauthenticated_user_actor"`

          default: unauthenticated_user_actor

        - `ip_address: string`

        - `user_agent: string`

        - `unauthenticated_email_address: optional string or null`

          format: email

      - `AnthropicActor object`

        - `type: optional "anthropic_actor"`

          default: anthropic_actor

        - `email_address: optional string or null`

          format: email

      - `SystemActor object`

        Automated background processing performed by Anthropic systems, acting
        without a user or customer credential.

        - `type: optional "system_actor"`

          default: system_actor

        - `service: optional string or null`

          Name of the automated process that performed the action, when known.

      - `AgentActor object`

        An agent acting under its own identity rather than a user's.

        - `type: optional "agent_actor"`

          default: agent_actor

        - `agent_id: string`

          The agent's ID, such as "cagt_01HX...".

      - `AdminAPIKeyActor object`

        - `type: optional "admin_api_key_actor"`

          default: admin_api_key_actor

        - `admin_api_key_id: string`

        - `ip_address: string`

        - `user_agent: string`

      - `ServiceAccountActor object`

        - `type: optional "service_account_actor"`

          default: service_account_actor

        - `ip_address: string`

        - `service_account_id: string`

        - `user_agent: string`

      - `ScimDirectorySyncActor object`

        - `type: optional "scim_directory_sync_actor"`

          default: scim_directory_sync_actor

        - `directory_id: string`

        - `workos_event_id: string`

        - `idp_connection_type: optional string or null`

      - `FederatedIdentityActor object`

        A federated external workload authenticated via a verified OIDC token.

        Carries the verified issuer, subject, and audience claims from the
        presented JWT.

        - `type: optional "federated_identity_actor"`

          default: federated_identity_actor

        - `issuer: string`

        - `subject: string`

        - `audience: optional array of string`

        - `ip_address: optional string or null`

        - `user_agent: optional string or null`

      - `FederatedActor object`

        An external identity asserted by a trusted provider — a cloud-provider
        gateway or a customer-registered federation issuer — acting without an
        Anthropic-provisioned account or service account.

        - `type: optional "federated_actor"`

          default: federated_actor

        - `provider: Aws or Azure or Gcp or Oidc`

          - `Aws object`

            Asserting party: the AWS account the organization is bound to.

            - `type: optional "aws"`

              default: aws

            - `account_id: string`

            - `signed_principal: string`

              The AWS-signed ARN of the IAM principal that requested the token.

          - `Azure object`

            Asserting party: the Azure subscription the organization is bound to.

            - `type: optional "azure"`

              default: azure

            - `subscription_id: string`

          - `Gcp object`

            Asserting party: the GCP project the organization is bound to.

            - `type: optional "gcp"`

              default: gcp

            - `project_number: string`

          - `Oidc object`

            Asserting party: a customer-registered OIDC federation issuer.

            - `type: optional "oidc"`

              default: oidc

            - `issuer: optional string or null`

              The federation issuer's URL. Null when the presented credential failed verification.

        - `ip_address: optional string or null`

        - `subject: optional string or null`

          The provider's verified identifier for the caller; its form depends on the provider.

        - `user_agent: optional string or null`

      - `AttestedDeviceActor object`

        An attested mobile device authenticated via Apple App Attest.

        - `type: optional "attested_device_actor"`

          default: attested_device_actor

        - `external_client_id: string`

        - `kid_hash: string`

        - `ip_address: optional string or null`

        - `user_agent: optional string or null`

    - `integration_id: string`

      Tagged ID of the GitHub integration, e.g. "claude_sync_source_01HX...".

    - `id: optional string`

      Unique identifier for the activity e.g. 'activity_abcd1234'

    - `created_at: optional string`

      When this activity occurred.

      format: date-time

    - `enabled: optional boolean or null`

      Whether the integration is enabled after this change.

    - `organization_id: optional string or null`

      Organization ID this activity is associated with

    - `organization_name: optional string or null`

      Name of the GitHub organization the integration was connected to, when known.

    - `organization_uuid: optional string or null`

      Organization UUID where the activity occurred. Null when the activity is not tied to an organization (for example, login and logout events or calls to the Compliance API).

    - `previous_enabled: optional boolean or null`

      Whether the integration was enabled before this change; null when the integration had never been configured.

    - `repository_name: optional string or null`

      Name of the GitHub repository the integration was connected to, when known.

  - `ClaudeGitHubIntegrationUpdated object`

    A GitHub integration's configuration was updated.

    - `type: optional "claude_github_integration_updated"`

      default: claude_github_integration_updated

    - `actor: APIActor or UserActor or UnauthenticatedUserActor or 9 more`

      - `APIActor object`

        - `type: optional "api_actor"`

          default: api_actor

        - `api_key_id: string`

        - `ip_address: string`

        - `user_agent: string`

      - `UserActor object`

        - `type: optional "user_actor"`

          default: user_actor

        - `email_address: string`

          format: email

        - `ip_address: string`

        - `user_agent: string`

        - `user_id: string`

      - `UnauthenticatedUserActor object`

        - `type: optional "unauthenticated_user_actor"`

          default: unauthenticated_user_actor

        - `ip_address: string`

        - `user_agent: string`

        - `unauthenticated_email_address: optional string or null`

          format: email

      - `AnthropicActor object`

        - `type: optional "anthropic_actor"`

          default: anthropic_actor

        - `email_address: optional string or null`

          format: email

      - `SystemActor object`

        Automated background processing performed by Anthropic systems, acting
        without a user or customer credential.

        - `type: optional "system_actor"`

          default: system_actor

        - `service: optional string or null`

          Name of the automated process that performed the action, when known.

      - `AgentActor object`

        An agent acting under its own identity rather than a user's.

        - `type: optional "agent_actor"`

          default: agent_actor

        - `agent_id: string`

          The agent's ID, such as "cagt_01HX...".

      - `AdminAPIKeyActor object`

        - `type: optional "admin_api_key_actor"`

          default: admin_api_key_actor

        - `admin_api_key_id: string`

        - `ip_address: string`

        - `user_agent: string`

      - `ServiceAccountActor object`

        - `type: optional "service_account_actor"`

          default: service_account_actor

        - `ip_address: string`

        - `service_account_id: string`

        - `user_agent: string`

      - `ScimDirectorySyncActor object`

        - `type: optional "scim_directory_sync_actor"`

          default: scim_directory_sync_actor

        - `directory_id: string`

        - `workos_event_id: string`

        - `idp_connection_type: optional string or null`

      - `FederatedIdentityActor object`

        A federated external workload authenticated via a verified OIDC token.

        Carries the verified issuer, subject, and audience claims from the
        presented JWT.

        - `type: optional "federated_identity_actor"`

          default: federated_identity_actor

        - `issuer: string`

        - `subject: string`

        - `audience: optional array of string`

        - `ip_address: optional string or null`

        - `user_agent: optional string or null`

      - `FederatedActor object`

        An external identity asserted by a trusted provider — a cloud-provider
        gateway or a customer-registered federation issuer — acting without an
        Anthropic-provisioned account or service account.

        - `type: optional "federated_actor"`

          default: federated_actor

        - `provider: Aws or Azure or Gcp or Oidc`

          - `Aws object`

            Asserting party: the AWS account the organization is bound to.

            - `type: optional "aws"`

              default: aws

            - `account_id: string`

            - `signed_principal: string`

              The AWS-signed ARN of the IAM principal that requested the token.

          - `Azure object`

            Asserting party: the Azure subscription the organization is bound to.

            - `type: optional "azure"`

              default: azure

            - `subscription_id: string`

          - `Gcp object`

            Asserting party: the GCP project the organization is bound to.

            - `type: optional "gcp"`

              default: gcp

            - `project_number: string`

          - `Oidc object`

            Asserting party: a customer-registered OIDC federation issuer.

            - `type: optional "oidc"`

              default: oidc

            - `issuer: optional string or null`

              The federation issuer's URL. Null when the presented credential failed verification.

        - `ip_address: optional string or null`

        - `subject: optional string or null`

          The provider's verified identifier for the caller; its form depends on the provider.

        - `user_agent: optional string or null`

      - `AttestedDeviceActor object`

        An attested mobile device authenticated via Apple App Attest.

        - `type: optional "attested_device_actor"`

          default: attested_device_actor

        - `external_client_id: string`

        - `kid_hash: string`

        - `ip_address: optional string or null`

        - `user_agent: optional string or null`

    - `integration_id: string`

      Tagged ID of the GitHub integration, e.g. "claude_sync_source_01HX...".

    - `id: optional string`

      Unique identifier for the activity e.g. 'activity_abcd1234'

    - `created_at: optional string`

      When this activity occurred.

      format: date-time

    - `organization_id: optional string or null`

      Organization ID this activity is associated with

    - `organization_name: optional string or null`

      Name of the GitHub organization the integration is connected to, when known.

    - `organization_uuid: optional string or null`

      Organization UUID where the activity occurred. Null when the activity is not tied to an organization (for example, login and logout events or calls to the Compliance API).

    - `repository_name: optional string or null`

      Name of the GitHub repository the integration is connected to, when known.

  - `GitHubAppInstallationLinked object`

    An installation of the Claude GitHub App or the Claude Approvals GitHub App (a GitHub organization or user account where the App is installed) was linked to the organization, letting the organization's Claude Code features act on that GitHub account's repositories through it.

    - `type: optional "github_app_installation_linked"`

      default: github_app_installation_linked

    - `actor: APIActor or UserActor or UnauthenticatedUserActor or 9 more`

      - `APIActor object`

        - `type: optional "api_actor"`

          default: api_actor

        - `api_key_id: string`

        - `ip_address: string`

        - `user_agent: string`

      - `UserActor object`

        - `type: optional "user_actor"`

          default: user_actor

        - `email_address: string`

          format: email

        - `ip_address: string`

        - `user_agent: string`

        - `user_id: string`

      - `UnauthenticatedUserActor object`

        - `type: optional "unauthenticated_user_actor"`

          default: unauthenticated_user_actor

        - `ip_address: string`

        - `user_agent: string`

        - `unauthenticated_email_address: optional string or null`

          format: email

      - `AnthropicActor object`

        - `type: optional "anthropic_actor"`

          default: anthropic_actor

        - `email_address: optional string or null`

          format: email

      - `SystemActor object`

        Automated background processing performed by Anthropic systems, acting
        without a user or customer credential.

        - `type: optional "system_actor"`

          default: system_actor

        - `service: optional string or null`

          Name of the automated process that performed the action, when known.

      - `AgentActor object`

        An agent acting under its own identity rather than a user's.

        - `type: optional "agent_actor"`

          default: agent_actor

        - `agent_id: string`

          The agent's ID, such as "cagt_01HX...".

      - `AdminAPIKeyActor object`

        - `type: optional "admin_api_key_actor"`

          default: admin_api_key_actor

        - `admin_api_key_id: string`

        - `ip_address: string`

        - `user_agent: string`

      - `ServiceAccountActor object`

        - `type: optional "service_account_actor"`

          default: service_account_actor

        - `ip_address: string`

        - `service_account_id: string`

        - `user_agent: string`

      - `ScimDirectorySyncActor object`

        - `type: optional "scim_directory_sync_actor"`

          default: scim_directory_sync_actor

        - `directory_id: string`

        - `workos_event_id: string`

        - `idp_connection_type: optional string or null`

      - `FederatedIdentityActor object`

        A federated external workload authenticated via a verified OIDC token.

        Carries the verified issuer, subject, and audience claims from the
        presented JWT.

        - `type: optional "federated_identity_actor"`

          default: federated_identity_actor

        - `issuer: string`

        - `subject: string`

        - `audience: optional array of string`

        - `ip_address: optional string or null`

        - `user_agent: optional string or null`

      - `FederatedActor object`

        An external identity asserted by a trusted provider — a cloud-provider
        gateway or a customer-registered federation issuer — acting without an
        Anthropic-provisioned account or service account.

        - `type: optional "federated_actor"`

          default: federated_actor

        - `provider: Aws or Azure or Gcp or Oidc`

          - `Aws object`

            Asserting party: the AWS account the organization is bound to.

            - `type: optional "aws"`

              default: aws

            - `account_id: string`

            - `signed_principal: string`

              The AWS-signed ARN of the IAM principal that requested the token.

          - `Azure object`

            Asserting party: the Azure subscription the organization is bound to.

            - `type: optional "azure"`

              default: azure

            - `subscription_id: string`

          - `Gcp object`

            Asserting party: the GCP project the organization is bound to.

            - `type: optional "gcp"`

              default: gcp

            - `project_number: string`

          - `Oidc object`

            Asserting party: a customer-registered OIDC federation issuer.

            - `type: optional "oidc"`

              default: oidc

            - `issuer: optional string or null`

              The federation issuer's URL. Null when the presented credential failed verification.

        - `ip_address: optional string or null`

        - `subject: optional string or null`

          The provider's verified identifier for the caller; its form depends on the provider.

        - `user_agent: optional string or null`

      - `AttestedDeviceActor object`

        An attested mobile device authenticated via Apple App Attest.

        - `type: optional "attested_device_actor"`

          default: attested_device_actor

        - `external_client_id: string`

        - `kid_hash: string`

        - `ip_address: optional string or null`

        - `user_agent: optional string or null`

    - `github_installation_id: number`

      Numeric GitHub ID of the installation that was linked

    - `id: optional string`

      Unique identifier for the activity e.g. 'activity_abcd1234'

    - `created_at: optional string`

      When this activity occurred.

      format: date-time

    - `github_account_login: optional string or null`

      Login of the GitHub organization or user account the App is installed on

    - `github_account_type: optional string or null`

      Whether that GitHub account is an organization or a user account, as reported by GitHub ("Organization" or "User")

    - `github_app: optional "claude_approvals" or "unspecified" or null`

      Which GitHub App the installation belongs to. Set only for the Claude Approvals GitHub App (`claude_approvals`); when absent, the installation belongs to the Claude GitHub App.

      - `"claude_approvals"`

      - `"unspecified"`

    - `organization_id: optional string or null`

      Organization ID this activity is associated with

    - `organization_uuid: optional string or null`

      Organization UUID where the activity occurred. Null when the activity is not tied to an organization (for example, login and logout events or calls to the Compliance API).

  - `GitHubAppInstallationUnlinked object`

    An installation of the Claude GitHub App or the Claude Approvals GitHub App was unlinked from the organization, so the organization's Claude Code features can no longer act on that GitHub account's repositories through it.

    - `type: optional "github_app_installation_unlinked"`

      default: github_app_installation_unlinked

    - `actor: APIActor or UserActor or UnauthenticatedUserActor or 9 more`

      - `APIActor object`

        - `type: optional "api_actor"`

          default: api_actor

        - `api_key_id: string`

        - `ip_address: string`

        - `user_agent: string`

      - `UserActor object`

        - `type: optional "user_actor"`

          default: user_actor

        - `email_address: string`

          format: email

        - `ip_address: string`

        - `user_agent: string`

        - `user_id: string`

      - `UnauthenticatedUserActor object`

        - `type: optional "unauthenticated_user_actor"`

          default: unauthenticated_user_actor

        - `ip_address: string`

        - `user_agent: string`

        - `unauthenticated_email_address: optional string or null`

          format: email

      - `AnthropicActor object`

        - `type: optional "anthropic_actor"`

          default: anthropic_actor

        - `email_address: optional string or null`

          format: email

      - `SystemActor object`

        Automated background processing performed by Anthropic systems, acting
        without a user or customer credential.

        - `type: optional "system_actor"`

          default: system_actor

        - `service: optional string or null`

          Name of the automated process that performed the action, when known.

      - `AgentActor object`

        An agent acting under its own identity rather than a user's.

        - `type: optional "agent_actor"`

          default: agent_actor

        - `agent_id: string`

          The agent's ID, such as "cagt_01HX...".

      - `AdminAPIKeyActor object`

        - `type: optional "admin_api_key_actor"`

          default: admin_api_key_actor

        - `admin_api_key_id: string`

        - `ip_address: string`

        - `user_agent: string`

      - `ServiceAccountActor object`

        - `type: optional "service_account_actor"`

          default: service_account_actor

        - `ip_address: string`

        - `service_account_id: string`

        - `user_agent: string`

      - `ScimDirectorySyncActor object`

        - `type: optional "scim_directory_sync_actor"`

          default: scim_directory_sync_actor

        - `directory_id: string`

        - `workos_event_id: string`

        - `idp_connection_type: optional string or null`

      - `FederatedIdentityActor object`

        A federated external workload authenticated via a verified OIDC token.

        Carries the verified issuer, subject, and audience claims from the
        presented JWT.

        - `type: optional "federated_identity_actor"`

          default: federated_identity_actor

        - `issuer: string`

        - `subject: string`

        - `audience: optional array of string`

        - `ip_address: optional string or null`

        - `user_agent: optional string or null`

      - `FederatedActor object`

        An external identity asserted by a trusted provider — a cloud-provider
        gateway or a customer-registered federation issuer — acting without an
        Anthropic-provisioned account or service account.

        - `type: optional "federated_actor"`

          default: federated_actor

        - `provider: Aws or Azure or Gcp or Oidc`

          - `Aws object`

            Asserting party: the AWS account the organization is bound to.

            - `type: optional "aws"`

              default: aws

            - `account_id: string`

            - `signed_principal: string`

              The AWS-signed ARN of the IAM principal that requested the token.

          - `Azure object`

            Asserting party: the Azure subscription the organization is bound to.

            - `type: optional "azure"`

              default: azure

            - `subscription_id: string`

          - `Gcp object`

            Asserting party: the GCP project the organization is bound to.

            - `type: optional "gcp"`

              default: gcp

            - `project_number: string`

          - `Oidc object`

            Asserting party: a customer-registered OIDC federation issuer.

            - `type: optional "oidc"`

              default: oidc

            - `issuer: optional string or null`

              The federation issuer's URL. Null when the presented credential failed verification.

        - `ip_address: optional string or null`

        - `subject: optional string or null`

          The provider's verified identifier for the caller; its form depends on the provider.

        - `user_agent: optional string or null`

      - `AttestedDeviceActor object`

        An attested mobile device authenticated via Apple App Attest.

        - `type: optional "attested_device_actor"`

          default: attested_device_actor

        - `external_client_id: string`

        - `kid_hash: string`

        - `ip_address: optional string or null`

        - `user_agent: optional string or null`

    - `github_installation_id: number`

      Numeric GitHub ID of the installation that was unlinked

    - `id: optional string`

      Unique identifier for the activity e.g. 'activity_abcd1234'

    - `created_at: optional string`

      When this activity occurred.

      format: date-time

    - `github_account_login: optional string or null`

      Login of the GitHub organization or user account the App is installed on

    - `github_account_type: optional string or null`

      Whether that GitHub account is an organization or a user account, as reported by GitHub ("Organization" or "User")

    - `github_app: optional "claude_approvals" or "unspecified" or null`

      Which GitHub App the installation belongs to. Set only for the Claude Approvals GitHub App (`claude_approvals`); when absent, the installation belongs to the Claude GitHub App.

      - `"claude_approvals"`

      - `"unspecified"`

    - `organization_id: optional string or null`

      Organization ID this activity is associated with

    - `organization_uuid: optional string or null`

      Organization UUID where the activity occurred. Null when the activity is not tied to an organization (for example, login and logout events or calls to the Compliance API).

  - `GitHubAppLinkAllowlistUpdated object`

    The organization's allowlist of GitHub accounts for the Claude GitHub App was turned on or off, or the accounts on it were changed.

    - `type: optional "github_app_link_allowlist_updated"`

      default: github_app_link_allowlist_updated

    - `actor: APIActor or UserActor or UnauthenticatedUserActor or 9 more`

      - `APIActor object`

        - `type: optional "api_actor"`

          default: api_actor

        - `api_key_id: string`

        - `ip_address: string`

        - `user_agent: string`

      - `UserActor object`

        - `type: optional "user_actor"`

          default: user_actor

        - `email_address: string`

          format: email

        - `ip_address: string`

        - `user_agent: string`

        - `user_id: string`

      - `UnauthenticatedUserActor object`

        - `type: optional "unauthenticated_user_actor"`

          default: unauthenticated_user_actor

        - `ip_address: string`

        - `user_agent: string`

        - `unauthenticated_email_address: optional string or null`

          format: email

      - `AnthropicActor object`

        - `type: optional "anthropic_actor"`

          default: anthropic_actor

        - `email_address: optional string or null`

          format: email

      - `SystemActor object`

        Automated background processing performed by Anthropic systems, acting
        without a user or customer credential.

        - `type: optional "system_actor"`

          default: system_actor

        - `service: optional string or null`

          Name of the automated process that performed the action, when known.

      - `AgentActor object`

        An agent acting under its own identity rather than a user's.

        - `type: optional "agent_actor"`

          default: agent_actor

        - `agent_id: string`

          The agent's ID, such as "cagt_01HX...".

      - `AdminAPIKeyActor object`

        - `type: optional "admin_api_key_actor"`

          default: admin_api_key_actor

        - `admin_api_key_id: string`

        - `ip_address: string`

        - `user_agent: string`

      - `ServiceAccountActor object`

        - `type: optional "service_account_actor"`

          default: service_account_actor

        - `ip_address: string`

        - `service_account_id: string`

        - `user_agent: string`

      - `ScimDirectorySyncActor object`

        - `type: optional "scim_directory_sync_actor"`

          default: scim_directory_sync_actor

        - `directory_id: string`

        - `workos_event_id: string`

        - `idp_connection_type: optional string or null`

      - `FederatedIdentityActor object`

        A federated external workload authenticated via a verified OIDC token.

        Carries the verified issuer, subject, and audience claims from the
        presented JWT.

        - `type: optional "federated_identity_actor"`

          default: federated_identity_actor

        - `issuer: string`

        - `subject: string`

        - `audience: optional array of string`

        - `ip_address: optional string or null`

        - `user_agent: optional string or null`

      - `FederatedActor object`

        An external identity asserted by a trusted provider — a cloud-provider
        gateway or a customer-registered federation issuer — acting without an
        Anthropic-provisioned account or service account.

        - `type: optional "federated_actor"`

          default: federated_actor

        - `provider: Aws or Azure or Gcp or Oidc`

          - `Aws object`

            Asserting party: the AWS account the organization is bound to.

            - `type: optional "aws"`

              default: aws

            - `account_id: string`

            - `signed_principal: string`

              The AWS-signed ARN of the IAM principal that requested the token.

          - `Azure object`

            Asserting party: the Azure subscription the organization is bound to.

            - `type: optional "azure"`

              default: azure

            - `subscription_id: string`

          - `Gcp object`

            Asserting party: the GCP project the organization is bound to.

            - `type: optional "gcp"`

              default: gcp

            - `project_number: string`

          - `Oidc object`

            Asserting party: a customer-registered OIDC federation issuer.

            - `type: optional "oidc"`

              default: oidc

            - `issuer: optional string or null`

              The federation issuer's URL. Null when the presented credential failed verification.

        - `ip_address: optional string or null`

        - `subject: optional string or null`

          The provider's verified identifier for the caller; its form depends on the provider.

        - `user_agent: optional string or null`

      - `AttestedDeviceActor object`

        An attested mobile device authenticated via Apple App Attest.

        - `type: optional "attested_device_actor"`

          default: attested_device_actor

        - `external_client_id: string`

        - `kid_hash: string`

        - `ip_address: optional string or null`

        - `user_agent: optional string or null`

    - `enabled: boolean`

      Whether the allowlist is on after the update.

    - `id: optional string`

      Unique identifier for the activity e.g. 'activity_abcd1234'

    - `created_at: optional string`

      When this activity occurred.

      format: date-time

    - `github_account_ids_added: optional array of number`

      Numeric GitHub IDs of the organization or user accounts that the update added to the allowlist. At most 1,000 entries.

    - `github_account_ids_removed: optional array of number`

      Numeric GitHub IDs of the organization or user accounts that the update removed from the allowlist. At most 1,000 entries.

    - `organization_id: optional string or null`

      Organization ID this activity is associated with

    - `organization_uuid: optional string or null`

      Organization UUID where the activity occurred. Null when the activity is not tied to an organization (for example, login and logout events or calls to the Compliance API).

  - `GitHubTokenImport object`

    A user attempted to import a personal GitHub access token for use with Claude Code. The `result` field indicates the outcome of the import (imported, rejected, or failed).

    - `type: optional "github_token_import"`

      default: github_token_import

    - `actor: APIActor or UserActor or UnauthenticatedUserActor or 9 more`

      - `APIActor object`

        - `type: optional "api_actor"`

          default: api_actor

        - `api_key_id: string`

        - `ip_address: string`

        - `user_agent: string`

      - `UserActor object`

        - `type: optional "user_actor"`

          default: user_actor

        - `email_address: string`

          format: email

        - `ip_address: string`

        - `user_agent: string`

        - `user_id: string`

      - `UnauthenticatedUserActor object`

        - `type: optional "unauthenticated_user_actor"`

          default: unauthenticated_user_actor

        - `ip_address: string`

        - `user_agent: string`

        - `unauthenticated_email_address: optional string or null`

          format: email

      - `AnthropicActor object`

        - `type: optional "anthropic_actor"`

          default: anthropic_actor

        - `email_address: optional string or null`

          format: email

      - `SystemActor object`

        Automated background processing performed by Anthropic systems, acting
        without a user or customer credential.

        - `type: optional "system_actor"`

          default: system_actor

        - `service: optional string or null`

          Name of the automated process that performed the action, when known.

      - `AgentActor object`

        An agent acting under its own identity rather than a user's.

        - `type: optional "agent_actor"`

          default: agent_actor

        - `agent_id: string`

          The agent's ID, such as "cagt_01HX...".

      - `AdminAPIKeyActor object`

        - `type: optional "admin_api_key_actor"`

          default: admin_api_key_actor

        - `admin_api_key_id: string`

        - `ip_address: string`

        - `user_agent: string`

      - `ServiceAccountActor object`

        - `type: optional "service_account_actor"`

          default: service_account_actor

        - `ip_address: string`

        - `service_account_id: string`

        - `user_agent: string`

      - `ScimDirectorySyncActor object`

        - `type: optional "scim_directory_sync_actor"`

          default: scim_directory_sync_actor

        - `directory_id: string`

        - `workos_event_id: string`

        - `idp_connection_type: optional string or null`

      - `FederatedIdentityActor object`

        A federated external workload authenticated via a verified OIDC token.

        Carries the verified issuer, subject, and audience claims from the
        presented JWT.

        - `type: optional "federated_identity_actor"`

          default: federated_identity_actor

        - `issuer: string`

        - `subject: string`

        - `audience: optional array of string`

        - `ip_address: optional string or null`

        - `user_agent: optional string or null`

      - `FederatedActor object`

        An external identity asserted by a trusted provider — a cloud-provider
        gateway or a customer-registered federation issuer — acting without an
        Anthropic-provisioned account or service account.

        - `type: optional "federated_actor"`

          default: federated_actor

        - `provider: Aws or Azure or Gcp or Oidc`

          - `Aws object`

            Asserting party: the AWS account the organization is bound to.

            - `type: optional "aws"`

              default: aws

            - `account_id: string`

            - `signed_principal: string`

              The AWS-signed ARN of the IAM principal that requested the token.

          - `Azure object`

            Asserting party: the Azure subscription the organization is bound to.

            - `type: optional "azure"`

              default: azure

            - `subscription_id: string`

          - `Gcp object`

            Asserting party: the GCP project the organization is bound to.

            - `type: optional "gcp"`

              default: gcp

            - `project_number: string`

          - `Oidc object`

            Asserting party: a customer-registered OIDC federation issuer.

            - `type: optional "oidc"`

              default: oidc

            - `issuer: optional string or null`

              The federation issuer's URL. Null when the presented credential failed verification.

        - `ip_address: optional string or null`

        - `subject: optional string or null`

          The provider's verified identifier for the caller; its form depends on the provider.

        - `user_agent: optional string or null`

      - `AttestedDeviceActor object`

        An attested mobile device authenticated via Apple App Attest.

        - `type: optional "attested_device_actor"`

          default: attested_device_actor

        - `external_client_id: string`

        - `kid_hash: string`

        - `ip_address: optional string or null`

        - `user_agent: optional string or null`

    - `result: "failed_internal" or "imported" or "rejected_feature_disabled" or 5 more`

      The outcome of the import.

      - `"failed_internal"`

      - `"imported"`

      - `"rejected_feature_disabled"`

      - `"rejected_invalid_credential"`

      - `"rejected_missing_repo_scope"`

      - `"rejected_tenant_not_ready"`

      - `"rejected_zdr_policy"`

      - `"unspecified"`

    - `source: string`

      How the token was imported.

    - `id: optional string`

      Unique identifier for the activity e.g. 'activity_abcd1234'

    - `created_at: optional string`

      When this activity occurred.

      format: date-time

    - `github_username: optional string or null`

      The GitHub username the imported token authenticates as, when known.

    - `granted_scopes: optional string or null`

      The scopes granted to the imported token, when available.

    - `organization_id: optional string or null`

      Organization ID this activity is associated with

    - `organization_uuid: optional string or null`

      Organization UUID where the activity occurred. Null when the activity is not tied to an organization (for example, login and logout events or calls to the Compliance API).

    - `token_fingerprint_sha256: optional string or null`

      Not populated.

  - `GitlabConfigurationCreated object`

    An organization admin created a self-managed GitLab configuration for syncing plugin marketplaces.

    - `type: optional "gitlab_configuration_created"`

      default: gitlab_configuration_created

    - `actor: APIActor or UserActor or UnauthenticatedUserActor or 9 more`

      - `APIActor object`

        - `type: optional "api_actor"`

          default: api_actor

        - `api_key_id: string`

        - `ip_address: string`

        - `user_agent: string`

      - `UserActor object`

        - `type: optional "user_actor"`

          default: user_actor

        - `email_address: string`

          format: email

        - `ip_address: string`

        - `user_agent: string`

        - `user_id: string`

      - `UnauthenticatedUserActor object`

        - `type: optional "unauthenticated_user_actor"`

          default: unauthenticated_user_actor

        - `ip_address: string`

        - `user_agent: string`

        - `unauthenticated_email_address: optional string or null`

          format: email

      - `AnthropicActor object`

        - `type: optional "anthropic_actor"`

          default: anthropic_actor

        - `email_address: optional string or null`

          format: email

      - `SystemActor object`

        Automated background processing performed by Anthropic systems, acting
        without a user or customer credential.

        - `type: optional "system_actor"`

          default: system_actor

        - `service: optional string or null`

          Name of the automated process that performed the action, when known.

      - `AgentActor object`

        An agent acting under its own identity rather than a user's.

        - `type: optional "agent_actor"`

          default: agent_actor

        - `agent_id: string`

          The agent's ID, such as "cagt_01HX...".

      - `AdminAPIKeyActor object`

        - `type: optional "admin_api_key_actor"`

          default: admin_api_key_actor

        - `admin_api_key_id: string`

        - `ip_address: string`

        - `user_agent: string`

      - `ServiceAccountActor object`

        - `type: optional "service_account_actor"`

          default: service_account_actor

        - `ip_address: string`

        - `service_account_id: string`

        - `user_agent: string`

      - `ScimDirectorySyncActor object`

        - `type: optional "scim_directory_sync_actor"`

          default: scim_directory_sync_actor

        - `directory_id: string`

        - `workos_event_id: string`

        - `idp_connection_type: optional string or null`

      - `FederatedIdentityActor object`

        A federated external workload authenticated via a verified OIDC token.

        Carries the verified issuer, subject, and audience claims from the
        presented JWT.

        - `type: optional "federated_identity_actor"`

          default: federated_identity_actor

        - `issuer: string`

        - `subject: string`

        - `audience: optional array of string`

        - `ip_address: optional string or null`

        - `user_agent: optional string or null`

      - `FederatedActor object`

        An external identity asserted by a trusted provider — a cloud-provider
        gateway or a customer-registered federation issuer — acting without an
        Anthropic-provisioned account or service account.

        - `type: optional "federated_actor"`

          default: federated_actor

        - `provider: Aws or Azure or Gcp or Oidc`

          - `Aws object`

            Asserting party: the AWS account the organization is bound to.

            - `type: optional "aws"`

              default: aws

            - `account_id: string`

            - `signed_principal: string`

              The AWS-signed ARN of the IAM principal that requested the token.

          - `Azure object`

            Asserting party: the Azure subscription the organization is bound to.

            - `type: optional "azure"`

              default: azure

            - `subscription_id: string`

          - `Gcp object`

            Asserting party: the GCP project the organization is bound to.

            - `type: optional "gcp"`

              default: gcp

            - `project_number: string`

          - `Oidc object`

            Asserting party: a customer-registered OIDC federation issuer.

            - `type: optional "oidc"`

              default: oidc

            - `issuer: optional string or null`

              The federation issuer's URL. Null when the presented credential failed verification.

        - `ip_address: optional string or null`

        - `subject: optional string or null`

          The provider's verified identifier for the caller; its form depends on the provider.

        - `user_agent: optional string or null`

      - `AttestedDeviceActor object`

        An attested mobile device authenticated via Apple App Attest.

        - `type: optional "attested_device_actor"`

          default: attested_device_actor

        - `external_client_id: string`

        - `kid_hash: string`

        - `ip_address: optional string or null`

        - `user_agent: optional string or null`

    - `gitlab_configuration_id: string`

      ID of the GitLab configuration

    - `id: optional string`

      Unique identifier for the activity e.g. 'activity_abcd1234'

    - `created_at: optional string`

      When this activity occurred.

      format: date-time

    - `display_name: optional string or null`

      Display name given to the configuration

    - `hostname: optional string or null`

      Hostname of the GitLab instance

    - `organization_id: optional string or null`

      Organization ID this activity is associated with

    - `organization_uuid: optional string or null`

      Organization UUID where the activity occurred. Null when the activity is not tied to an organization (for example, login and logout events or calls to the Compliance API).

    - `port: optional number or null`

      Custom port, if not the HTTPS default

  - `GitlabConfigurationDeleted object`

    An organization admin deleted a self-managed GitLab configuration.

    - `type: optional "gitlab_configuration_deleted"`

      default: gitlab_configuration_deleted

    - `actor: APIActor or UserActor or UnauthenticatedUserActor or 9 more`

      - `APIActor object`

        - `type: optional "api_actor"`

          default: api_actor

        - `api_key_id: string`

        - `ip_address: string`

        - `user_agent: string`

      - `UserActor object`

        - `type: optional "user_actor"`

          default: user_actor

        - `email_address: string`

          format: email

        - `ip_address: string`

        - `user_agent: string`

        - `user_id: string`

      - `UnauthenticatedUserActor object`

        - `type: optional "unauthenticated_user_actor"`

          default: unauthenticated_user_actor

        - `ip_address: string`

        - `user_agent: string`

        - `unauthenticated_email_address: optional string or null`

          format: email

      - `AnthropicActor object`

        - `type: optional "anthropic_actor"`

          default: anthropic_actor

        - `email_address: optional string or null`

          format: email

      - `SystemActor object`

        Automated background processing performed by Anthropic systems, acting
        without a user or customer credential.

        - `type: optional "system_actor"`

          default: system_actor

        - `service: optional string or null`

          Name of the automated process that performed the action, when known.

      - `AgentActor object`

        An agent acting under its own identity rather than a user's.

        - `type: optional "agent_actor"`

          default: agent_actor

        - `agent_id: string`

          The agent's ID, such as "cagt_01HX...".

      - `AdminAPIKeyActor object`

        - `type: optional "admin_api_key_actor"`

          default: admin_api_key_actor

        - `admin_api_key_id: string`

        - `ip_address: string`

        - `user_agent: string`

      - `ServiceAccountActor object`

        - `type: optional "service_account_actor"`

          default: service_account_actor

        - `ip_address: string`

        - `service_account_id: string`

        - `user_agent: string`

      - `ScimDirectorySyncActor object`

        - `type: optional "scim_directory_sync_actor"`

          default: scim_directory_sync_actor

        - `directory_id: string`

        - `workos_event_id: string`

        - `idp_connection_type: optional string or null`

      - `FederatedIdentityActor object`

        A federated external workload authenticated via a verified OIDC token.

        Carries the verified issuer, subject, and audience claims from the
        presented JWT.

        - `type: optional "federated_identity_actor"`

          default: federated_identity_actor

        - `issuer: string`

        - `subject: string`

        - `audience: optional array of string`

        - `ip_address: optional string or null`

        - `user_agent: optional string or null`

      - `FederatedActor object`

        An external identity asserted by a trusted provider — a cloud-provider
        gateway or a customer-registered federation issuer — acting without an
        Anthropic-provisioned account or service account.

        - `type: optional "federated_actor"`

          default: federated_actor

        - `provider: Aws or Azure or Gcp or Oidc`

          - `Aws object`

            Asserting party: the AWS account the organization is bound to.

            - `type: optional "aws"`

              default: aws

            - `account_id: string`

            - `signed_principal: string`

              The AWS-signed ARN of the IAM principal that requested the token.

          - `Azure object`

            Asserting party: the Azure subscription the organization is bound to.

            - `type: optional "azure"`

              default: azure

            - `subscription_id: string`

          - `Gcp object`

            Asserting party: the GCP project the organization is bound to.

            - `type: optional "gcp"`

              default: gcp

            - `project_number: string`

          - `Oidc object`

            Asserting party: a customer-registered OIDC federation issuer.

            - `type: optional "oidc"`

              default: oidc

            - `issuer: optional string or null`

              The federation issuer's URL. Null when the presented credential failed verification.

        - `ip_address: optional string or null`

        - `subject: optional string or null`

          The provider's verified identifier for the caller; its form depends on the provider.

        - `user_agent: optional string or null`

      - `AttestedDeviceActor object`

        An attested mobile device authenticated via Apple App Attest.

        - `type: optional "attested_device_actor"`

          default: attested_device_actor

        - `external_client_id: string`

        - `kid_hash: string`

        - `ip_address: optional string or null`

        - `user_agent: optional string or null`

    - `gitlab_configuration_id: string`

      ID of the GitLab configuration

    - `id: optional string`

      Unique identifier for the activity e.g. 'activity_abcd1234'

    - `created_at: optional string`

      When this activity occurred.

      format: date-time

    - `display_name: optional string or null`

      Display name the configuration had when deleted

    - `hostname: optional string or null`

      Hostname of the GitLab instance

    - `organization_id: optional string or null`

      Organization ID this activity is associated with

    - `organization_uuid: optional string or null`

      Organization UUID where the activity occurred. Null when the activity is not tied to an organization (for example, login and logout events or calls to the Compliance API).

    - `port: optional number or null`

      Custom port, if not the HTTPS default

  - `GitlabConfigurationUpdated object`

    An organization admin updated a self-managed GitLab configuration. Previous/new field pairs are recorded only for settings that changed in the update; secret credentials are never recorded, only whether they were replaced.

    - `type: optional "gitlab_configuration_updated"`

      default: gitlab_configuration_updated

    - `actor: APIActor or UserActor or UnauthenticatedUserActor or 9 more`

      - `APIActor object`

        - `type: optional "api_actor"`

          default: api_actor

        - `api_key_id: string`

        - `ip_address: string`

        - `user_agent: string`

      - `UserActor object`

        - `type: optional "user_actor"`

          default: user_actor

        - `email_address: string`

          format: email

        - `ip_address: string`

        - `user_agent: string`

        - `user_id: string`

      - `UnauthenticatedUserActor object`

        - `type: optional "unauthenticated_user_actor"`

          default: unauthenticated_user_actor

        - `ip_address: string`

        - `user_agent: string`

        - `unauthenticated_email_address: optional string or null`

          format: email

      - `AnthropicActor object`

        - `type: optional "anthropic_actor"`

          default: anthropic_actor

        - `email_address: optional string or null`

          format: email

      - `SystemActor object`

        Automated background processing performed by Anthropic systems, acting
        without a user or customer credential.

        - `type: optional "system_actor"`

          default: system_actor

        - `service: optional string or null`

          Name of the automated process that performed the action, when known.

      - `AgentActor object`

        An agent acting under its own identity rather than a user's.

        - `type: optional "agent_actor"`

          default: agent_actor

        - `agent_id: string`

          The agent's ID, such as "cagt_01HX...".

      - `AdminAPIKeyActor object`

        - `type: optional "admin_api_key_actor"`

          default: admin_api_key_actor

        - `admin_api_key_id: string`

        - `ip_address: string`

        - `user_agent: string`

      - `ServiceAccountActor object`

        - `type: optional "service_account_actor"`

          default: service_account_actor

        - `ip_address: string`

        - `service_account_id: string`

        - `user_agent: string`

      - `ScimDirectorySyncActor object`

        - `type: optional "scim_directory_sync_actor"`

          default: scim_directory_sync_actor

        - `directory_id: string`

        - `workos_event_id: string`

        - `idp_connection_type: optional string or null`

      - `FederatedIdentityActor object`

        A federated external workload authenticated via a verified OIDC token.

        Carries the verified issuer, subject, and audience claims from the
        presented JWT.

        - `type: optional "federated_identity_actor"`

          default: federated_identity_actor

        - `issuer: string`

        - `subject: string`

        - `audience: optional array of string`

        - `ip_address: optional string or null`

        - `user_agent: optional string or null`

      - `FederatedActor object`

        An external identity asserted by a trusted provider — a cloud-provider
        gateway or a customer-registered federation issuer — acting without an
        Anthropic-provisioned account or service account.

        - `type: optional "federated_actor"`

          default: federated_actor

        - `provider: Aws or Azure or Gcp or Oidc`

          - `Aws object`

            Asserting party: the AWS account the organization is bound to.

            - `type: optional "aws"`

              default: aws

            - `account_id: string`

            - `signed_principal: string`

              The AWS-signed ARN of the IAM principal that requested the token.

          - `Azure object`

            Asserting party: the Azure subscription the organization is bound to.

            - `type: optional "azure"`

              default: azure

            - `subscription_id: string`

          - `Gcp object`

            Asserting party: the GCP project the organization is bound to.

            - `type: optional "gcp"`

              default: gcp

            - `project_number: string`

          - `Oidc object`

            Asserting party: a customer-registered OIDC federation issuer.

            - `type: optional "oidc"`

              default: oidc

            - `issuer: optional string or null`

              The federation issuer's URL. Null when the presented credential failed verification.

        - `ip_address: optional string or null`

        - `subject: optional string or null`

          The provider's verified identifier for the caller; its form depends on the provider.

        - `user_agent: optional string or null`

      - `AttestedDeviceActor object`

        An attested mobile device authenticated via Apple App Attest.

        - `type: optional "attested_device_actor"`

          default: attested_device_actor

        - `external_client_id: string`

        - `kid_hash: string`

        - `ip_address: optional string or null`

        - `user_agent: optional string or null`

    - `gitlab_configuration_id: string`

      ID of the GitLab configuration

    - `id: optional string`

      Unique identifier for the activity e.g. 'activity_abcd1234'

    - `access_token_updated: optional boolean or null`

      Whether the access token was replaced in this update

    - `created_at: optional string`

      When this activity occurred.

      format: date-time

    - `custom_ca_certificate_updated: optional boolean or null`

      Whether the custom CA certificate was replaced in this update

    - `display_name: optional string or null`

      New display name, when it changed

    - `hostname: optional string or null`

      Hostname of the GitLab instance (immutable; included for context)

    - `is_active: optional boolean or null`

      New active state, when it changed

    - `organization_id: optional string or null`

      Organization ID this activity is associated with

    - `organization_uuid: optional string or null`

      Organization UUID where the activity occurred. Null when the activity is not tied to an organization (for example, login and logout events or calls to the Compliance API).

    - `port: optional number or null`

      New port, when it changed

    - `previous_display_name: optional string or null`

      Display name before the change, when it changed

    - `previous_is_active: optional boolean or null`

      Active state before the change, when it changed

    - `previous_port: optional number or null`

      Port before the change, when it changed

  - `ClaudeGdriveIntegrationCreated object`

    A Google Drive integration was enabled for the organization.

    - `type: optional "claude_gdrive_integration_created"`

      default: claude_gdrive_integration_created

    - `actor: APIActor or UserActor or UnauthenticatedUserActor or 9 more`

      - `APIActor object`

        - `type: optional "api_actor"`

          default: api_actor

        - `api_key_id: string`

        - `ip_address: string`

        - `user_agent: string`

      - `UserActor object`

        - `type: optional "user_actor"`

          default: user_actor

        - `email_address: string`

          format: email

        - `ip_address: string`

        - `user_agent: string`

        - `user_id: string`

      - `UnauthenticatedUserActor object`

        - `type: optional "unauthenticated_user_actor"`

          default: unauthenticated_user_actor

        - `ip_address: string`

        - `user_agent: string`

        - `unauthenticated_email_address: optional string or null`

          format: email

      - `AnthropicActor object`

        - `type: optional "anthropic_actor"`

          default: anthropic_actor

        - `email_address: optional string or null`

          format: email

      - `SystemActor object`

        Automated background processing performed by Anthropic systems, acting
        without a user or customer credential.

        - `type: optional "system_actor"`

          default: system_actor

        - `service: optional string or null`

          Name of the automated process that performed the action, when known.

      - `AgentActor object`

        An agent acting under its own identity rather than a user's.

        - `type: optional "agent_actor"`

          default: agent_actor

        - `agent_id: string`

          The agent's ID, such as "cagt_01HX...".

      - `AdminAPIKeyActor object`

        - `type: optional "admin_api_key_actor"`

          default: admin_api_key_actor

        - `admin_api_key_id: string`

        - `ip_address: string`

        - `user_agent: string`

      - `ServiceAccountActor object`

        - `type: optional "service_account_actor"`

          default: service_account_actor

        - `ip_address: string`

        - `service_account_id: string`

        - `user_agent: string`

      - `ScimDirectorySyncActor object`

        - `type: optional "scim_directory_sync_actor"`

          default: scim_directory_sync_actor

        - `directory_id: string`

        - `workos_event_id: string`

        - `idp_connection_type: optional string or null`

      - `FederatedIdentityActor object`

        A federated external workload authenticated via a verified OIDC token.

        Carries the verified issuer, subject, and audience claims from the
        presented JWT.

        - `type: optional "federated_identity_actor"`

          default: federated_identity_actor

        - `issuer: string`

        - `subject: string`

        - `audience: optional array of string`

        - `ip_address: optional string or null`

        - `user_agent: optional string or null`

      - `FederatedActor object`

        An external identity asserted by a trusted provider — a cloud-provider
        gateway or a customer-registered federation issuer — acting without an
        Anthropic-provisioned account or service account.

        - `type: optional "federated_actor"`

          default: federated_actor

        - `provider: Aws or Azure or Gcp or Oidc`

          - `Aws object`

            Asserting party: the AWS account the organization is bound to.

            - `type: optional "aws"`

              default: aws

            - `account_id: string`

            - `signed_principal: string`

              The AWS-signed ARN of the IAM principal that requested the token.

          - `Azure object`

            Asserting party: the Azure subscription the organization is bound to.

            - `type: optional "azure"`

              default: azure

            - `subscription_id: string`

          - `Gcp object`

            Asserting party: the GCP project the organization is bound to.

            - `type: optional "gcp"`

              default: gcp

            - `project_number: string`

          - `Oidc object`

            Asserting party: a customer-registered OIDC federation issuer.

            - `type: optional "oidc"`

              default: oidc

            - `issuer: optional string or null`

              The federation issuer's URL. Null when the presented credential failed verification.

        - `ip_address: optional string or null`

        - `subject: optional string or null`

          The provider's verified identifier for the caller; its form depends on the provider.

        - `user_agent: optional string or null`

      - `AttestedDeviceActor object`

        An attested mobile device authenticated via Apple App Attest.

        - `type: optional "attested_device_actor"`

          default: attested_device_actor

        - `external_client_id: string`

        - `kid_hash: string`

        - `ip_address: optional string or null`

        - `user_agent: optional string or null`

    - `integration_id: string`

      Tagged ID of the Google Drive integration, e.g. "claude_sync_source_01HX...".

    - `id: optional string`

      Unique identifier for the activity e.g. 'activity_abcd1234'

    - `attestations: optional array of object`

      Legal attestations given with this change, such as "safe_for_phi"; empty when the request carried none.

      - `type: string`

        Attestation type, such as "safe_for_phi" (acceptance of the HIPAA notice shown for the change).

      - `content_hash: string`

        Digest of the legal text that was accepted, identifying its version, as the actor's client reported it (not verified against a known document).

    - `created_at: optional string`

      When this activity occurred.

      format: date-time

    - `folder_id: optional string or null`

      Identifier of the Google Drive folder the integration is connected to, when known.

    - `organization_id: optional string or null`

      Organization ID this activity is associated with

    - `organization_uuid: optional string or null`

      Organization UUID where the activity occurred. Null when the activity is not tied to an organization (for example, login and logout events or calls to the Compliance API).

  - `ClaudeGdriveIntegrationDeleted object`

    A Google Drive integration was disabled for the organization.

    - `type: optional "claude_gdrive_integration_deleted"`

      default: claude_gdrive_integration_deleted

    - `actor: APIActor or UserActor or UnauthenticatedUserActor or 9 more`

      - `APIActor object`

        - `type: optional "api_actor"`

          default: api_actor

        - `api_key_id: string`

        - `ip_address: string`

        - `user_agent: string`

      - `UserActor object`

        - `type: optional "user_actor"`

          default: user_actor

        - `email_address: string`

          format: email

        - `ip_address: string`

        - `user_agent: string`

        - `user_id: string`

      - `UnauthenticatedUserActor object`

        - `type: optional "unauthenticated_user_actor"`

          default: unauthenticated_user_actor

        - `ip_address: string`

        - `user_agent: string`

        - `unauthenticated_email_address: optional string or null`

          format: email

      - `AnthropicActor object`

        - `type: optional "anthropic_actor"`

          default: anthropic_actor

        - `email_address: optional string or null`

          format: email

      - `SystemActor object`

        Automated background processing performed by Anthropic systems, acting
        without a user or customer credential.

        - `type: optional "system_actor"`

          default: system_actor

        - `service: optional string or null`

          Name of the automated process that performed the action, when known.

      - `AgentActor object`

        An agent acting under its own identity rather than a user's.

        - `type: optional "agent_actor"`

          default: agent_actor

        - `agent_id: string`

          The agent's ID, such as "cagt_01HX...".

      - `AdminAPIKeyActor object`

        - `type: optional "admin_api_key_actor"`

          default: admin_api_key_actor

        - `admin_api_key_id: string`

        - `ip_address: string`

        - `user_agent: string`

      - `ServiceAccountActor object`

        - `type: optional "service_account_actor"`

          default: service_account_actor

        - `ip_address: string`

        - `service_account_id: string`

        - `user_agent: string`

      - `ScimDirectorySyncActor object`

        - `type: optional "scim_directory_sync_actor"`

          default: scim_directory_sync_actor

        - `directory_id: string`

        - `workos_event_id: string`

        - `idp_connection_type: optional string or null`

      - `FederatedIdentityActor object`

        A federated external workload authenticated via a verified OIDC token.

        Carries the verified issuer, subject, and audience claims from the
        presented JWT.

        - `type: optional "federated_identity_actor"`

          default: federated_identity_actor

        - `issuer: string`

        - `subject: string`

        - `audience: optional array of string`

        - `ip_address: optional string or null`

        - `user_agent: optional string or null`

      - `FederatedActor object`

        An external identity asserted by a trusted provider — a cloud-provider
        gateway or a customer-registered federation issuer — acting without an
        Anthropic-provisioned account or service account.

        - `type: optional "federated_actor"`

          default: federated_actor

        - `provider: Aws or Azure or Gcp or Oidc`

          - `Aws object`

            Asserting party: the AWS account the organization is bound to.

            - `type: optional "aws"`

              default: aws

            - `account_id: string`

            - `signed_principal: string`

              The AWS-signed ARN of the IAM principal that requested the token.

          - `Azure object`

            Asserting party: the Azure subscription the organization is bound to.

            - `type: optional "azure"`

              default: azure

            - `subscription_id: string`

          - `Gcp object`

            Asserting party: the GCP project the organization is bound to.

            - `type: optional "gcp"`

              default: gcp

            - `project_number: string`

          - `Oidc object`

            Asserting party: a customer-registered OIDC federation issuer.

            - `type: optional "oidc"`

              default: oidc

            - `issuer: optional string or null`

              The federation issuer's URL. Null when the presented credential failed verification.

        - `ip_address: optional string or null`

        - `subject: optional string or null`

          The provider's verified identifier for the caller; its form depends on the provider.

        - `user_agent: optional string or null`

      - `AttestedDeviceActor object`

        An attested mobile device authenticated via Apple App Attest.

        - `type: optional "attested_device_actor"`

          default: attested_device_actor

        - `external_client_id: string`

        - `kid_hash: string`

        - `ip_address: optional string or null`

        - `user_agent: optional string or null`

    - `integration_id: string`

      Tagged ID of the Google Drive integration, e.g. "claude_sync_source_01HX...".

    - `id: optional string`

      Unique identifier for the activity e.g. 'activity_abcd1234'

    - `created_at: optional string`

      When this activity occurred.

      format: date-time

    - `folder_id: optional string or null`

      Identifier of the Google Drive folder the integration was connected to, when known.

    - `organization_id: optional string or null`

      Organization ID this activity is associated with

    - `organization_uuid: optional string or null`

      Organization UUID where the activity occurred. Null when the activity is not tied to an organization (for example, login and logout events or calls to the Compliance API).

  - `ClaudeGdriveIntegrationUpdated object`

    A Google Drive integration's configuration was updated.

    - `type: optional "claude_gdrive_integration_updated"`

      default: claude_gdrive_integration_updated

    - `actor: APIActor or UserActor or UnauthenticatedUserActor or 9 more`

      - `APIActor object`

        - `type: optional "api_actor"`

          default: api_actor

        - `api_key_id: string`

        - `ip_address: string`

        - `user_agent: string`

      - `UserActor object`

        - `type: optional "user_actor"`

          default: user_actor

        - `email_address: string`

          format: email

        - `ip_address: string`

        - `user_agent: string`

        - `user_id: string`

      - `UnauthenticatedUserActor object`

        - `type: optional "unauthenticated_user_actor"`

          default: unauthenticated_user_actor

        - `ip_address: string`

        - `user_agent: string`

        - `unauthenticated_email_address: optional string or null`

          format: email

      - `AnthropicActor object`

        - `type: optional "anthropic_actor"`

          default: anthropic_actor

        - `email_address: optional string or null`

          format: email

      - `SystemActor object`

        Automated background processing performed by Anthropic systems, acting
        without a user or customer credential.

        - `type: optional "system_actor"`

          default: system_actor

        - `service: optional string or null`

          Name of the automated process that performed the action, when known.

      - `AgentActor object`

        An agent acting under its own identity rather than a user's.

        - `type: optional "agent_actor"`

          default: agent_actor

        - `agent_id: string`

          The agent's ID, such as "cagt_01HX...".

      - `AdminAPIKeyActor object`

        - `type: optional "admin_api_key_actor"`

          default: admin_api_key_actor

        - `admin_api_key_id: string`

        - `ip_address: string`

        - `user_agent: string`

      - `ServiceAccountActor object`

        - `type: optional "service_account_actor"`

          default: service_account_actor

        - `ip_address: string`

        - `service_account_id: string`

        - `user_agent: string`

      - `ScimDirectorySyncActor object`

        - `type: optional "scim_directory_sync_actor"`

          default: scim_directory_sync_actor

        - `directory_id: string`

        - `workos_event_id: string`

        - `idp_connection_type: optional string or null`

      - `FederatedIdentityActor object`

        A federated external workload authenticated via a verified OIDC token.

        Carries the verified issuer, subject, and audience claims from the
        presented JWT.

        - `type: optional "federated_identity_actor"`

          default: federated_identity_actor

        - `issuer: string`

        - `subject: string`

        - `audience: optional array of string`

        - `ip_address: optional string or null`

        - `user_agent: optional string or null`

      - `FederatedActor object`

        An external identity asserted by a trusted provider — a cloud-provider
        gateway or a customer-registered federation issuer — acting without an
        Anthropic-provisioned account or service account.

        - `type: optional "federated_actor"`

          default: federated_actor

        - `provider: Aws or Azure or Gcp or Oidc`

          - `Aws object`

            Asserting party: the AWS account the organization is bound to.

            - `type: optional "aws"`

              default: aws

            - `account_id: string`

            - `signed_principal: string`

              The AWS-signed ARN of the IAM principal that requested the token.

          - `Azure object`

            Asserting party: the Azure subscription the organization is bound to.

            - `type: optional "azure"`

              default: azure

            - `subscription_id: string`

          - `Gcp object`

            Asserting party: the GCP project the organization is bound to.

            - `type: optional "gcp"`

              default: gcp

            - `project_number: string`

          - `Oidc object`

            Asserting party: a customer-registered OIDC federation issuer.

            - `type: optional "oidc"`

              default: oidc

            - `issuer: optional string or null`

              The federation issuer's URL. Null when the presented credential failed verification.

        - `ip_address: optional string or null`

        - `subject: optional string or null`

          The provider's verified identifier for the caller; its form depends on the provider.

        - `user_agent: optional string or null`

      - `AttestedDeviceActor object`

        An attested mobile device authenticated via Apple App Attest.

        - `type: optional "attested_device_actor"`

          default: attested_device_actor

        - `external_client_id: string`

        - `kid_hash: string`

        - `ip_address: optional string or null`

        - `user_agent: optional string or null`

    - `integration_id: string`

      Tagged ID of the Google Drive integration, e.g. "claude_sync_source_01HX...".

    - `id: optional string`

      Unique identifier for the activity e.g. 'activity_abcd1234'

    - `created_at: optional string`

      When this activity occurred.

      format: date-time

    - `folder_id: optional string or null`

      Identifier of the Google Drive folder the integration is connected to, when known.

    - `organization_id: optional string or null`

      Organization ID this activity is associated with

    - `organization_uuid: optional string or null`

      Organization UUID where the activity occurred. Null when the activity is not tied to an organization (for example, login and logout events or calls to the Compliance API).

  - `GroupCreated object`

    A group was created (RBAC admin or SCIM provisioning).

    - `type: optional "group_created"`

      default: group_created

    - `actor: APIActor or UserActor or UnauthenticatedUserActor or 9 more`

      - `APIActor object`

        - `type: optional "api_actor"`

          default: api_actor

        - `api_key_id: string`

        - `ip_address: string`

        - `user_agent: string`

      - `UserActor object`

        - `type: optional "user_actor"`

          default: user_actor

        - `email_address: string`

          format: email

        - `ip_address: string`

        - `user_agent: string`

        - `user_id: string`

      - `UnauthenticatedUserActor object`

        - `type: optional "unauthenticated_user_actor"`

          default: unauthenticated_user_actor

        - `ip_address: string`

        - `user_agent: string`

        - `unauthenticated_email_address: optional string or null`

          format: email

      - `AnthropicActor object`

        - `type: optional "anthropic_actor"`

          default: anthropic_actor

        - `email_address: optional string or null`

          format: email

      - `SystemActor object`

        Automated background processing performed by Anthropic systems, acting
        without a user or customer credential.

        - `type: optional "system_actor"`

          default: system_actor

        - `service: optional string or null`

          Name of the automated process that performed the action, when known.

      - `AgentActor object`

        An agent acting under its own identity rather than a user's.

        - `type: optional "agent_actor"`

          default: agent_actor

        - `agent_id: string`

          The agent's ID, such as "cagt_01HX...".

      - `AdminAPIKeyActor object`

        - `type: optional "admin_api_key_actor"`

          default: admin_api_key_actor

        - `admin_api_key_id: string`

        - `ip_address: string`

        - `user_agent: string`

      - `ServiceAccountActor object`

        - `type: optional "service_account_actor"`

          default: service_account_actor

        - `ip_address: string`

        - `service_account_id: string`

        - `user_agent: string`

      - `ScimDirectorySyncActor object`

        - `type: optional "scim_directory_sync_actor"`

          default: scim_directory_sync_actor

        - `directory_id: string`

        - `workos_event_id: string`

        - `idp_connection_type: optional string or null`

      - `FederatedIdentityActor object`

        A federated external workload authenticated via a verified OIDC token.

        Carries the verified issuer, subject, and audience claims from the
        presented JWT.

        - `type: optional "federated_identity_actor"`

          default: federated_identity_actor

        - `issuer: string`

        - `subject: string`

        - `audience: optional array of string`

        - `ip_address: optional string or null`

        - `user_agent: optional string or null`

      - `FederatedActor object`

        An external identity asserted by a trusted provider — a cloud-provider
        gateway or a customer-registered federation issuer — acting without an
        Anthropic-provisioned account or service account.

        - `type: optional "federated_actor"`

          default: federated_actor

        - `provider: Aws or Azure or Gcp or Oidc`

          - `Aws object`

            Asserting party: the AWS account the organization is bound to.

            - `type: optional "aws"`

              default: aws

            - `account_id: string`

            - `signed_principal: string`

              The AWS-signed ARN of the IAM principal that requested the token.

          - `Azure object`

            Asserting party: the Azure subscription the organization is bound to.

            - `type: optional "azure"`

              default: azure

            - `subscription_id: string`

          - `Gcp object`

            Asserting party: the GCP project the organization is bound to.

            - `type: optional "gcp"`

              default: gcp

            - `project_number: string`

          - `Oidc object`

            Asserting party: a customer-registered OIDC federation issuer.

            - `type: optional "oidc"`

              default: oidc

            - `issuer: optional string or null`

              The federation issuer's URL. Null when the presented credential failed verification.

        - `ip_address: optional string or null`

        - `subject: optional string or null`

          The provider's verified identifier for the caller; its form depends on the provider.

        - `user_agent: optional string or null`

      - `AttestedDeviceActor object`

        An attested mobile device authenticated via Apple App Attest.

        - `type: optional "attested_device_actor"`

          default: attested_device_actor

        - `external_client_id: string`

        - `kid_hash: string`

        - `ip_address: optional string or null`

        - `user_agent: optional string or null`

    - `group_id: string`

      Tagged ID of the created group

    - `group_name: string`

      Name of the created group

    - `id: optional string`

      Unique identifier for the activity e.g. 'activity_abcd1234'

    - `created_at: optional string`

      When this activity occurred.

      format: date-time

    - `organization_id: optional string or null`

      Organization ID this activity is associated with

    - `organization_uuid: optional string or null`

      Organization UUID where the activity occurred. Null when the activity is not tied to an organization (for example, login and logout events or calls to the Compliance API).

  - `GroupDeleted object`

    A group was deleted (RBAC admin or SCIM provisioning).

    - `type: optional "group_deleted"`

      default: group_deleted

    - `actor: APIActor or UserActor or UnauthenticatedUserActor or 9 more`

      - `APIActor object`

        - `type: optional "api_actor"`

          default: api_actor

        - `api_key_id: string`

        - `ip_address: string`

        - `user_agent: string`

      - `UserActor object`

        - `type: optional "user_actor"`

          default: user_actor

        - `email_address: string`

          format: email

        - `ip_address: string`

        - `user_agent: string`

        - `user_id: string`

      - `UnauthenticatedUserActor object`

        - `type: optional "unauthenticated_user_actor"`

          default: unauthenticated_user_actor

        - `ip_address: string`

        - `user_agent: string`

        - `unauthenticated_email_address: optional string or null`

          format: email

      - `AnthropicActor object`

        - `type: optional "anthropic_actor"`

          default: anthropic_actor

        - `email_address: optional string or null`

          format: email

      - `SystemActor object`

        Automated background processing performed by Anthropic systems, acting
        without a user or customer credential.

        - `type: optional "system_actor"`

          default: system_actor

        - `service: optional string or null`

          Name of the automated process that performed the action, when known.

      - `AgentActor object`

        An agent acting under its own identity rather than a user's.

        - `type: optional "agent_actor"`

          default: agent_actor

        - `agent_id: string`

          The agent's ID, such as "cagt_01HX...".

      - `AdminAPIKeyActor object`

        - `type: optional "admin_api_key_actor"`

          default: admin_api_key_actor

        - `admin_api_key_id: string`

        - `ip_address: string`

        - `user_agent: string`

      - `ServiceAccountActor object`

        - `type: optional "service_account_actor"`

          default: service_account_actor

        - `ip_address: string`

        - `service_account_id: string`

        - `user_agent: string`

      - `ScimDirectorySyncActor object`

        - `type: optional "scim_directory_sync_actor"`

          default: scim_directory_sync_actor

        - `directory_id: string`

        - `workos_event_id: string`

        - `idp_connection_type: optional string or null`

      - `FederatedIdentityActor object`

        A federated external workload authenticated via a verified OIDC token.

        Carries the verified issuer, subject, and audience claims from the
        presented JWT.

        - `type: optional "federated_identity_actor"`

          default: federated_identity_actor

        - `issuer: string`

        - `subject: string`

        - `audience: optional array of string`

        - `ip_address: optional string or null`

        - `user_agent: optional string or null`

      - `FederatedActor object`

        An external identity asserted by a trusted provider — a cloud-provider
        gateway or a customer-registered federation issuer — acting without an
        Anthropic-provisioned account or service account.

        - `type: optional "federated_actor"`

          default: federated_actor

        - `provider: Aws or Azure or Gcp or Oidc`

          - `Aws object`

            Asserting party: the AWS account the organization is bound to.

            - `type: optional "aws"`

              default: aws

            - `account_id: string`

            - `signed_principal: string`

              The AWS-signed ARN of the IAM principal that requested the token.

          - `Azure object`

            Asserting party: the Azure subscription the organization is bound to.

            - `type: optional "azure"`

              default: azure

            - `subscription_id: string`

          - `Gcp object`

            Asserting party: the GCP project the organization is bound to.

            - `type: optional "gcp"`

              default: gcp

            - `project_number: string`

          - `Oidc object`

            Asserting party: a customer-registered OIDC federation issuer.

            - `type: optional "oidc"`

              default: oidc

            - `issuer: optional string or null`

              The federation issuer's URL. Null when the presented credential failed verification.

        - `ip_address: optional string or null`

        - `subject: optional string or null`

          The provider's verified identifier for the caller; its form depends on the provider.

        - `user_agent: optional string or null`

      - `AttestedDeviceActor object`

        An attested mobile device authenticated via Apple App Attest.

        - `type: optional "attested_device_actor"`

          default: attested_device_actor

        - `external_client_id: string`

        - `kid_hash: string`

        - `ip_address: optional string or null`

        - `user_agent: optional string or null`

    - `group_id: string`

      Tagged ID of the deleted group

    - `id: optional string`

      Unique identifier for the activity e.g. 'activity_abcd1234'

    - `created_at: optional string`

      When this activity occurred.

      format: date-time

    - `organization_id: optional string or null`

      Organization ID this activity is associated with

    - `organization_uuid: optional string or null`

      Organization UUID where the activity occurred. Null when the activity is not tied to an organization (for example, login and logout events or calls to the Compliance API).

  - `GroupListViewed object`

    Admin viewed the list of RBAC groups.

    - `type: optional "group_list_viewed"`

      default: group_list_viewed

    - `actor: APIActor or UserActor or UnauthenticatedUserActor or 9 more`

      - `APIActor object`

        - `type: optional "api_actor"`

          default: api_actor

        - `api_key_id: string`

        - `ip_address: string`

        - `user_agent: string`

      - `UserActor object`

        - `type: optional "user_actor"`

          default: user_actor

        - `email_address: string`

          format: email

        - `ip_address: string`

        - `user_agent: string`

        - `user_id: string`

      - `UnauthenticatedUserActor object`

        - `type: optional "unauthenticated_user_actor"`

          default: unauthenticated_user_actor

        - `ip_address: string`

        - `user_agent: string`

        - `unauthenticated_email_address: optional string or null`

          format: email

      - `AnthropicActor object`

        - `type: optional "anthropic_actor"`

          default: anthropic_actor

        - `email_address: optional string or null`

          format: email

      - `SystemActor object`

        Automated background processing performed by Anthropic systems, acting
        without a user or customer credential.

        - `type: optional "system_actor"`

          default: system_actor

        - `service: optional string or null`

          Name of the automated process that performed the action, when known.

      - `AgentActor object`

        An agent acting under its own identity rather than a user's.

        - `type: optional "agent_actor"`

          default: agent_actor

        - `agent_id: string`

          The agent's ID, such as "cagt_01HX...".

      - `AdminAPIKeyActor object`

        - `type: optional "admin_api_key_actor"`

          default: admin_api_key_actor

        - `admin_api_key_id: string`

        - `ip_address: string`

        - `user_agent: string`

      - `ServiceAccountActor object`

        - `type: optional "service_account_actor"`

          default: service_account_actor

        - `ip_address: string`

        - `service_account_id: string`

        - `user_agent: string`

      - `ScimDirectorySyncActor object`

        - `type: optional "scim_directory_sync_actor"`

          default: scim_directory_sync_actor

        - `directory_id: string`

        - `workos_event_id: string`

        - `idp_connection_type: optional string or null`

      - `FederatedIdentityActor object`

        A federated external workload authenticated via a verified OIDC token.

        Carries the verified issuer, subject, and audience claims from the
        presented JWT.

        - `type: optional "federated_identity_actor"`

          default: federated_identity_actor

        - `issuer: string`

        - `subject: string`

        - `audience: optional array of string`

        - `ip_address: optional string or null`

        - `user_agent: optional string or null`

      - `FederatedActor object`

        An external identity asserted by a trusted provider — a cloud-provider
        gateway or a customer-registered federation issuer — acting without an
        Anthropic-provisioned account or service account.

        - `type: optional "federated_actor"`

          default: federated_actor

        - `provider: Aws or Azure or Gcp or Oidc`

          - `Aws object`

            Asserting party: the AWS account the organization is bound to.

            - `type: optional "aws"`

              default: aws

            - `account_id: string`

            - `signed_principal: string`

              The AWS-signed ARN of the IAM principal that requested the token.

          - `Azure object`

            Asserting party: the Azure subscription the organization is bound to.

            - `type: optional "azure"`

              default: azure

            - `subscription_id: string`

          - `Gcp object`

            Asserting party: the GCP project the organization is bound to.

            - `type: optional "gcp"`

              default: gcp

            - `project_number: string`

          - `Oidc object`

            Asserting party: a customer-registered OIDC federation issuer.

            - `type: optional "oidc"`

              default: oidc

            - `issuer: optional string or null`

              The federation issuer's URL. Null when the presented credential failed verification.

        - `ip_address: optional string or null`

        - `subject: optional string or null`

          The provider's verified identifier for the caller; its form depends on the provider.

        - `user_agent: optional string or null`

      - `AttestedDeviceActor object`

        An attested mobile device authenticated via Apple App Attest.

        - `type: optional "attested_device_actor"`

          default: attested_device_actor

        - `external_client_id: string`

        - `kid_hash: string`

        - `ip_address: optional string or null`

        - `user_agent: optional string or null`

    - `id: optional string`

      Unique identifier for the activity e.g. 'activity_abcd1234'

    - `created_at: optional string`

      When this activity occurred.

      format: date-time

    - `organization_id: optional string or null`

      Organization ID this activity is associated with

    - `organization_uuid: optional string or null`

      Organization UUID where the activity occurred. Null when the activity is not tied to an organization (for example, login and logout events or calls to the Compliance API).

  - `GroupMemberAdded object`

    One or more members were added to a group.

    - `type: optional "group_member_added"`

      default: group_member_added

    - `actor: APIActor or UserActor or UnauthenticatedUserActor or 9 more`

      - `APIActor object`

        - `type: optional "api_actor"`

          default: api_actor

        - `api_key_id: string`

        - `ip_address: string`

        - `user_agent: string`

      - `UserActor object`

        - `type: optional "user_actor"`

          default: user_actor

        - `email_address: string`

          format: email

        - `ip_address: string`

        - `user_agent: string`

        - `user_id: string`

      - `UnauthenticatedUserActor object`

        - `type: optional "unauthenticated_user_actor"`

          default: unauthenticated_user_actor

        - `ip_address: string`

        - `user_agent: string`

        - `unauthenticated_email_address: optional string or null`

          format: email

      - `AnthropicActor object`

        - `type: optional "anthropic_actor"`

          default: anthropic_actor

        - `email_address: optional string or null`

          format: email

      - `SystemActor object`

        Automated background processing performed by Anthropic systems, acting
        without a user or customer credential.

        - `type: optional "system_actor"`

          default: system_actor

        - `service: optional string or null`

          Name of the automated process that performed the action, when known.

      - `AgentActor object`

        An agent acting under its own identity rather than a user's.

        - `type: optional "agent_actor"`

          default: agent_actor

        - `agent_id: string`

          The agent's ID, such as "cagt_01HX...".

      - `AdminAPIKeyActor object`

        - `type: optional "admin_api_key_actor"`

          default: admin_api_key_actor

        - `admin_api_key_id: string`

        - `ip_address: string`

        - `user_agent: string`

      - `ServiceAccountActor object`

        - `type: optional "service_account_actor"`

          default: service_account_actor

        - `ip_address: string`

        - `service_account_id: string`

        - `user_agent: string`

      - `ScimDirectorySyncActor object`

        - `type: optional "scim_directory_sync_actor"`

          default: scim_directory_sync_actor

        - `directory_id: string`

        - `workos_event_id: string`

        - `idp_connection_type: optional string or null`

      - `FederatedIdentityActor object`

        A federated external workload authenticated via a verified OIDC token.

        Carries the verified issuer, subject, and audience claims from the
        presented JWT.

        - `type: optional "federated_identity_actor"`

          default: federated_identity_actor

        - `issuer: string`

        - `subject: string`

        - `audience: optional array of string`

        - `ip_address: optional string or null`

        - `user_agent: optional string or null`

      - `FederatedActor object`

        An external identity asserted by a trusted provider — a cloud-provider
        gateway or a customer-registered federation issuer — acting without an
        Anthropic-provisioned account or service account.

        - `type: optional "federated_actor"`

          default: federated_actor

        - `provider: Aws or Azure or Gcp or Oidc`

          - `Aws object`

            Asserting party: the AWS account the organization is bound to.

            - `type: optional "aws"`

              default: aws

            - `account_id: string`

            - `signed_principal: string`

              The AWS-signed ARN of the IAM principal that requested the token.

          - `Azure object`

            Asserting party: the Azure subscription the organization is bound to.

            - `type: optional "azure"`

              default: azure

            - `subscription_id: string`

          - `Gcp object`

            Asserting party: the GCP project the organization is bound to.

            - `type: optional "gcp"`

              default: gcp

            - `project_number: string`

          - `Oidc object`

            Asserting party: a customer-registered OIDC federation issuer.

            - `type: optional "oidc"`

              default: oidc

            - `issuer: optional string or null`

              The federation issuer's URL. Null when the presented credential failed verification.

        - `ip_address: optional string or null`

        - `subject: optional string or null`

          The provider's verified identifier for the caller; its form depends on the provider.

        - `user_agent: optional string or null`

      - `AttestedDeviceActor object`

        An attested mobile device authenticated via Apple App Attest.

        - `type: optional "attested_device_actor"`

          default: attested_device_actor

        - `external_client_id: string`

        - `kid_hash: string`

        - `ip_address: optional string or null`

        - `user_agent: optional string or null`

    - `group_id: string`

      Tagged ID of the group

    - `id: optional string`

      Unique identifier for the activity e.g. 'activity_abcd1234'

    - `created_at: optional string`

      When this activity occurred.

      format: date-time

    - `member_ids: optional array of string`

      Tagged IDs of the members added: user IDs, or service account IDs (svac_...) when a service account was added

    - `organization_id: optional string or null`

      Organization ID this activity is associated with

    - `organization_uuid: optional string or null`

      Organization UUID where the activity occurred. Null when the activity is not tied to an organization (for example, login and logout events or calls to the Compliance API).

  - `GroupMemberAdditionFailed object`

    A request to add members to a group failed. Some of the requested members may have been added before the failure.

    - `type: optional "group_member_addition_failed"`

      default: group_member_addition_failed

    - `actor: APIActor or UserActor or UnauthenticatedUserActor or 9 more`

      - `APIActor object`

        - `type: optional "api_actor"`

          default: api_actor

        - `api_key_id: string`

        - `ip_address: string`

        - `user_agent: string`

      - `UserActor object`

        - `type: optional "user_actor"`

          default: user_actor

        - `email_address: string`

          format: email

        - `ip_address: string`

        - `user_agent: string`

        - `user_id: string`

      - `UnauthenticatedUserActor object`

        - `type: optional "unauthenticated_user_actor"`

          default: unauthenticated_user_actor

        - `ip_address: string`

        - `user_agent: string`

        - `unauthenticated_email_address: optional string or null`

          format: email

      - `AnthropicActor object`

        - `type: optional "anthropic_actor"`

          default: anthropic_actor

        - `email_address: optional string or null`

          format: email

      - `SystemActor object`

        Automated background processing performed by Anthropic systems, acting
        without a user or customer credential.

        - `type: optional "system_actor"`

          default: system_actor

        - `service: optional string or null`

          Name of the automated process that performed the action, when known.

      - `AgentActor object`

        An agent acting under its own identity rather than a user's.

        - `type: optional "agent_actor"`

          default: agent_actor

        - `agent_id: string`

          The agent's ID, such as "cagt_01HX...".

      - `AdminAPIKeyActor object`

        - `type: optional "admin_api_key_actor"`

          default: admin_api_key_actor

        - `admin_api_key_id: string`

        - `ip_address: string`

        - `user_agent: string`

      - `ServiceAccountActor object`

        - `type: optional "service_account_actor"`

          default: service_account_actor

        - `ip_address: string`

        - `service_account_id: string`

        - `user_agent: string`

      - `ScimDirectorySyncActor object`

        - `type: optional "scim_directory_sync_actor"`

          default: scim_directory_sync_actor

        - `directory_id: string`

        - `workos_event_id: string`

        - `idp_connection_type: optional string or null`

      - `FederatedIdentityActor object`

        A federated external workload authenticated via a verified OIDC token.

        Carries the verified issuer, subject, and audience claims from the
        presented JWT.

        - `type: optional "federated_identity_actor"`

          default: federated_identity_actor

        - `issuer: string`

        - `subject: string`

        - `audience: optional array of string`

        - `ip_address: optional string or null`

        - `user_agent: optional string or null`

      - `FederatedActor object`

        An external identity asserted by a trusted provider — a cloud-provider
        gateway or a customer-registered federation issuer — acting without an
        Anthropic-provisioned account or service account.

        - `type: optional "federated_actor"`

          default: federated_actor

        - `provider: Aws or Azure or Gcp or Oidc`

          - `Aws object`

            Asserting party: the AWS account the organization is bound to.

            - `type: optional "aws"`

              default: aws

            - `account_id: string`

            - `signed_principal: string`

              The AWS-signed ARN of the IAM principal that requested the token.

          - `Azure object`

            Asserting party: the Azure subscription the organization is bound to.

            - `type: optional "azure"`

              default: azure

            - `subscription_id: string`

          - `Gcp object`

            Asserting party: the GCP project the organization is bound to.

            - `type: optional "gcp"`

              default: gcp

            - `project_number: string`

          - `Oidc object`

            Asserting party: a customer-registered OIDC federation issuer.

            - `type: optional "oidc"`

              default: oidc

            - `issuer: optional string or null`

              The federation issuer's URL. Null when the presented credential failed verification.

        - `ip_address: optional string or null`

        - `subject: optional string or null`

          The provider's verified identifier for the caller; its form depends on the provider.

        - `user_agent: optional string or null`

      - `AttestedDeviceActor object`

        An attested mobile device authenticated via Apple App Attest.

        - `type: optional "attested_device_actor"`

          default: attested_device_actor

        - `external_client_id: string`

        - `kid_hash: string`

        - `ip_address: optional string or null`

        - `user_agent: optional string or null`

    - `group_id: string`

      Tagged ID of the group

    - `id: optional string`

      Unique identifier for the activity e.g. 'activity_abcd1234'

    - `created_at: optional string`

      When this activity occurred.

      format: date-time

    - `member_ids: optional array of string`

      Tagged IDs of the members the request attempted to add

    - `organization_id: optional string or null`

      Organization ID this activity is associated with

    - `organization_uuid: optional string or null`

      Organization UUID where the activity occurred. Null when the activity is not tied to an organization (for example, login and logout events or calls to the Compliance API).

  - `GroupMemberListViewed object`

    Admin viewed the members of an RBAC group.

    - `type: optional "group_member_list_viewed"`

      default: group_member_list_viewed

    - `actor: APIActor or UserActor or UnauthenticatedUserActor or 9 more`

      - `APIActor object`

        - `type: optional "api_actor"`

          default: api_actor

        - `api_key_id: string`

        - `ip_address: string`

        - `user_agent: string`

      - `UserActor object`

        - `type: optional "user_actor"`

          default: user_actor

        - `email_address: string`

          format: email

        - `ip_address: string`

        - `user_agent: string`

        - `user_id: string`

      - `UnauthenticatedUserActor object`

        - `type: optional "unauthenticated_user_actor"`

          default: unauthenticated_user_actor

        - `ip_address: string`

        - `user_agent: string`

        - `unauthenticated_email_address: optional string or null`

          format: email

      - `AnthropicActor object`

        - `type: optional "anthropic_actor"`

          default: anthropic_actor

        - `email_address: optional string or null`

          format: email

      - `SystemActor object`

        Automated background processing performed by Anthropic systems, acting
        without a user or customer credential.

        - `type: optional "system_actor"`

          default: system_actor

        - `service: optional string or null`

          Name of the automated process that performed the action, when known.

      - `AgentActor object`

        An agent acting under its own identity rather than a user's.

        - `type: optional "agent_actor"`

          default: agent_actor

        - `agent_id: string`

          The agent's ID, such as "cagt_01HX...".

      - `AdminAPIKeyActor object`

        - `type: optional "admin_api_key_actor"`

          default: admin_api_key_actor

        - `admin_api_key_id: string`

        - `ip_address: string`

        - `user_agent: string`

      - `ServiceAccountActor object`

        - `type: optional "service_account_actor"`

          default: service_account_actor

        - `ip_address: string`

        - `service_account_id: string`

        - `user_agent: string`

      - `ScimDirectorySyncActor object`

        - `type: optional "scim_directory_sync_actor"`

          default: scim_directory_sync_actor

        - `directory_id: string`

        - `workos_event_id: string`

        - `idp_connection_type: optional string or null`

      - `FederatedIdentityActor object`

        A federated external workload authenticated via a verified OIDC token.

        Carries the verified issuer, subject, and audience claims from the
        presented JWT.

        - `type: optional "federated_identity_actor"`

          default: federated_identity_actor

        - `issuer: string`

        - `subject: string`

        - `audience: optional array of string`

        - `ip_address: optional string or null`

        - `user_agent: optional string or null`

      - `FederatedActor object`

        An external identity asserted by a trusted provider — a cloud-provider
        gateway or a customer-registered federation issuer — acting without an
        Anthropic-provisioned account or service account.

        - `type: optional "federated_actor"`

          default: federated_actor

        - `provider: Aws or Azure or Gcp or Oidc`

          - `Aws object`

            Asserting party: the AWS account the organization is bound to.

            - `type: optional "aws"`

              default: aws

            - `account_id: string`

            - `signed_principal: string`

              The AWS-signed ARN of the IAM principal that requested the token.

          - `Azure object`

            Asserting party: the Azure subscription the organization is bound to.

            - `type: optional "azure"`

              default: azure

            - `subscription_id: string`

          - `Gcp object`

            Asserting party: the GCP project the organization is bound to.

            - `type: optional "gcp"`

              default: gcp

            - `project_number: string`

          - `Oidc object`

            Asserting party: a customer-registered OIDC federation issuer.

            - `type: optional "oidc"`

              default: oidc

            - `issuer: optional string or null`

              The federation issuer's URL. Null when the presented credential failed verification.

        - `ip_address: optional string or null`

        - `subject: optional string or null`

          The provider's verified identifier for the caller; its form depends on the provider.

        - `user_agent: optional string or null`

      - `AttestedDeviceActor object`

        An attested mobile device authenticated via Apple App Attest.

        - `type: optional "attested_device_actor"`

          default: attested_device_actor

        - `external_client_id: string`

        - `kid_hash: string`

        - `ip_address: optional string or null`

        - `user_agent: optional string or null`

    - `group_id: string`

      Tagged ID of the group

    - `id: optional string`

      Unique identifier for the activity e.g. 'activity_abcd1234'

    - `created_at: optional string`

      When this activity occurred.

      format: date-time

    - `organization_id: optional string or null`

      Organization ID this activity is associated with

    - `organization_uuid: optional string or null`

      Organization UUID where the activity occurred. Null when the activity is not tied to an organization (for example, login and logout events or calls to the Compliance API).

  - `GroupMemberRemovalFailed object`

    A request to remove members from a group failed. Some of the requested members may have been removed before the failure.

    - `type: optional "group_member_removal_failed"`

      default: group_member_removal_failed

    - `actor: APIActor or UserActor or UnauthenticatedUserActor or 9 more`

      - `APIActor object`

        - `type: optional "api_actor"`

          default: api_actor

        - `api_key_id: string`

        - `ip_address: string`

        - `user_agent: string`

      - `UserActor object`

        - `type: optional "user_actor"`

          default: user_actor

        - `email_address: string`

          format: email

        - `ip_address: string`

        - `user_agent: string`

        - `user_id: string`

      - `UnauthenticatedUserActor object`

        - `type: optional "unauthenticated_user_actor"`

          default: unauthenticated_user_actor

        - `ip_address: string`

        - `user_agent: string`

        - `unauthenticated_email_address: optional string or null`

          format: email

      - `AnthropicActor object`

        - `type: optional "anthropic_actor"`

          default: anthropic_actor

        - `email_address: optional string or null`

          format: email

      - `SystemActor object`

        Automated background processing performed by Anthropic systems, acting
        without a user or customer credential.

        - `type: optional "system_actor"`

          default: system_actor

        - `service: optional string or null`

          Name of the automated process that performed the action, when known.

      - `AgentActor object`

        An agent acting under its own identity rather than a user's.

        - `type: optional "agent_actor"`

          default: agent_actor

        - `agent_id: string`

          The agent's ID, such as "cagt_01HX...".

      - `AdminAPIKeyActor object`

        - `type: optional "admin_api_key_actor"`

          default: admin_api_key_actor

        - `admin_api_key_id: string`

        - `ip_address: string`

        - `user_agent: string`

      - `ServiceAccountActor object`

        - `type: optional "service_account_actor"`

          default: service_account_actor

        - `ip_address: string`

        - `service_account_id: string`

        - `user_agent: string`

      - `ScimDirectorySyncActor object`

        - `type: optional "scim_directory_sync_actor"`

          default: scim_directory_sync_actor

        - `directory_id: string`

        - `workos_event_id: string`

        - `idp_connection_type: optional string or null`

      - `FederatedIdentityActor object`

        A federated external workload authenticated via a verified OIDC token.

        Carries the verified issuer, subject, and audience claims from the
        presented JWT.

        - `type: optional "federated_identity_actor"`

          default: federated_identity_actor

        - `issuer: string`

        - `subject: string`

        - `audience: optional array of string`

        - `ip_address: optional string or null`

        - `user_agent: optional string or null`

      - `FederatedActor object`

        An external identity asserted by a trusted provider — a cloud-provider
        gateway or a customer-registered federation issuer — acting without an
        Anthropic-provisioned account or service account.

        - `type: optional "federated_actor"`

          default: federated_actor

        - `provider: Aws or Azure or Gcp or Oidc`

          - `Aws object`

            Asserting party: the AWS account the organization is bound to.

            - `type: optional "aws"`

              default: aws

            - `account_id: string`

            - `signed_principal: string`

              The AWS-signed ARN of the IAM principal that requested the token.

          - `Azure object`

            Asserting party: the Azure subscription the organization is bound to.

            - `type: optional "azure"`

              default: azure

            - `subscription_id: string`

          - `Gcp object`

            Asserting party: the GCP project the organization is bound to.

            - `type: optional "gcp"`

              default: gcp

            - `project_number: string`

          - `Oidc object`

            Asserting party: a customer-registered OIDC federation issuer.

            - `type: optional "oidc"`

              default: oidc

            - `issuer: optional string or null`

              The federation issuer's URL. Null when the presented credential failed verification.

        - `ip_address: optional string or null`

        - `subject: optional string or null`

          The provider's verified identifier for the caller; its form depends on the provider.

        - `user_agent: optional string or null`

      - `AttestedDeviceActor object`

        An attested mobile device authenticated via Apple App Attest.

        - `type: optional "attested_device_actor"`

          default: attested_device_actor

        - `external_client_id: string`

        - `kid_hash: string`

        - `ip_address: optional string or null`

        - `user_agent: optional string or null`

    - `group_id: string`

      Tagged ID of the group

    - `id: optional string`

      Unique identifier for the activity e.g. 'activity_abcd1234'

    - `created_at: optional string`

      When this activity occurred.

      format: date-time

    - `member_ids: optional array of string`

      Tagged IDs of the members the request attempted to remove. These are always recorded as user IDs, since whether a member was a service account is only established once its removal succeeds

    - `organization_id: optional string or null`

      Organization ID this activity is associated with

    - `organization_uuid: optional string or null`

      Organization UUID where the activity occurred. Null when the activity is not tied to an organization (for example, login and logout events or calls to the Compliance API).

  - `GroupMemberRemoved object`

    One or more members were removed from a group.

    - `type: optional "group_member_removed"`

      default: group_member_removed

    - `actor: APIActor or UserActor or UnauthenticatedUserActor or 9 more`

      - `APIActor object`

        - `type: optional "api_actor"`

          default: api_actor

        - `api_key_id: string`

        - `ip_address: string`

        - `user_agent: string`

      - `UserActor object`

        - `type: optional "user_actor"`

          default: user_actor

        - `email_address: string`

          format: email

        - `ip_address: string`

        - `user_agent: string`

        - `user_id: string`

      - `UnauthenticatedUserActor object`

        - `type: optional "unauthenticated_user_actor"`

          default: unauthenticated_user_actor

        - `ip_address: string`

        - `user_agent: string`

        - `unauthenticated_email_address: optional string or null`

          format: email

      - `AnthropicActor object`

        - `type: optional "anthropic_actor"`

          default: anthropic_actor

        - `email_address: optional string or null`

          format: email

      - `SystemActor object`

        Automated background processing performed by Anthropic systems, acting
        without a user or customer credential.

        - `type: optional "system_actor"`

          default: system_actor

        - `service: optional string or null`

          Name of the automated process that performed the action, when known.

      - `AgentActor object`

        An agent acting under its own identity rather than a user's.

        - `type: optional "agent_actor"`

          default: agent_actor

        - `agent_id: string`

          The agent's ID, such as "cagt_01HX...".

      - `AdminAPIKeyActor object`

        - `type: optional "admin_api_key_actor"`

          default: admin_api_key_actor

        - `admin_api_key_id: string`

        - `ip_address: string`

        - `user_agent: string`

      - `ServiceAccountActor object`

        - `type: optional "service_account_actor"`

          default: service_account_actor

        - `ip_address: string`

        - `service_account_id: string`

        - `user_agent: string`

      - `ScimDirectorySyncActor object`

        - `type: optional "scim_directory_sync_actor"`

          default: scim_directory_sync_actor

        - `directory_id: string`

        - `workos_event_id: string`

        - `idp_connection_type: optional string or null`

      - `FederatedIdentityActor object`

        A federated external workload authenticated via a verified OIDC token.

        Carries the verified issuer, subject, and audience claims from the
        presented JWT.

        - `type: optional "federated_identity_actor"`

          default: federated_identity_actor

        - `issuer: string`

        - `subject: string`

        - `audience: optional array of string`

        - `ip_address: optional string or null`

        - `user_agent: optional string or null`

      - `FederatedActor object`

        An external identity asserted by a trusted provider — a cloud-provider
        gateway or a customer-registered federation issuer — acting without an
        Anthropic-provisioned account or service account.

        - `type: optional "federated_actor"`

          default: federated_actor

        - `provider: Aws or Azure or Gcp or Oidc`

          - `Aws object`

            Asserting party: the AWS account the organization is bound to.

            - `type: optional "aws"`

              default: aws

            - `account_id: string`

            - `signed_principal: string`

              The AWS-signed ARN of the IAM principal that requested the token.

          - `Azure object`

            Asserting party: the Azure subscription the organization is bound to.

            - `type: optional "azure"`

              default: azure

            - `subscription_id: string`

          - `Gcp object`

            Asserting party: the GCP project the organization is bound to.

            - `type: optional "gcp"`

              default: gcp

            - `project_number: string`

          - `Oidc object`

            Asserting party: a customer-registered OIDC federation issuer.

            - `type: optional "oidc"`

              default: oidc

            - `issuer: optional string or null`

              The federation issuer's URL. Null when the presented credential failed verification.

        - `ip_address: optional string or null`

        - `subject: optional string or null`

          The provider's verified identifier for the caller; its form depends on the provider.

        - `user_agent: optional string or null`

      - `AttestedDeviceActor object`

        An attested mobile device authenticated via Apple App Attest.

        - `type: optional "attested_device_actor"`

          default: attested_device_actor

        - `external_client_id: string`

        - `kid_hash: string`

        - `ip_address: optional string or null`

        - `user_agent: optional string or null`

    - `group_id: string`

      Tagged ID of the group

    - `id: optional string`

      Unique identifier for the activity e.g. 'activity_abcd1234'

    - `created_at: optional string`

      When this activity occurred.

      format: date-time

    - `member_ids: optional array of string`

      Tagged IDs of the members removed: user IDs, or service account IDs (svac_...) when a service account was removed. A requested member that was not in the group is listed as a user ID

    - `organization_id: optional string or null`

      Organization ID this activity is associated with

    - `organization_uuid: optional string or null`

      Organization UUID where the activity occurred. Null when the activity is not tied to an organization (for example, login and logout events or calls to the Compliance API).

  - `GroupProjectSharesRevoked object`

    An RBAC group's project shares in one organization were revoked in bulk.

    - `type: optional "group_project_shares_revoked"`

      default: group_project_shares_revoked

    - `actor: APIActor or UserActor or UnauthenticatedUserActor or 9 more`

      - `APIActor object`

        - `type: optional "api_actor"`

          default: api_actor

        - `api_key_id: string`

        - `ip_address: string`

        - `user_agent: string`

      - `UserActor object`

        - `type: optional "user_actor"`

          default: user_actor

        - `email_address: string`

          format: email

        - `ip_address: string`

        - `user_agent: string`

        - `user_id: string`

      - `UnauthenticatedUserActor object`

        - `type: optional "unauthenticated_user_actor"`

          default: unauthenticated_user_actor

        - `ip_address: string`

        - `user_agent: string`

        - `unauthenticated_email_address: optional string or null`

          format: email

      - `AnthropicActor object`

        - `type: optional "anthropic_actor"`

          default: anthropic_actor

        - `email_address: optional string or null`

          format: email

      - `SystemActor object`

        Automated background processing performed by Anthropic systems, acting
        without a user or customer credential.

        - `type: optional "system_actor"`

          default: system_actor

        - `service: optional string or null`

          Name of the automated process that performed the action, when known.

      - `AgentActor object`

        An agent acting under its own identity rather than a user's.

        - `type: optional "agent_actor"`

          default: agent_actor

        - `agent_id: string`

          The agent's ID, such as "cagt_01HX...".

      - `AdminAPIKeyActor object`

        - `type: optional "admin_api_key_actor"`

          default: admin_api_key_actor

        - `admin_api_key_id: string`

        - `ip_address: string`

        - `user_agent: string`

      - `ServiceAccountActor object`

        - `type: optional "service_account_actor"`

          default: service_account_actor

        - `ip_address: string`

        - `service_account_id: string`

        - `user_agent: string`

      - `ScimDirectorySyncActor object`

        - `type: optional "scim_directory_sync_actor"`

          default: scim_directory_sync_actor

        - `directory_id: string`

        - `workos_event_id: string`

        - `idp_connection_type: optional string or null`

      - `FederatedIdentityActor object`

        A federated external workload authenticated via a verified OIDC token.

        Carries the verified issuer, subject, and audience claims from the
        presented JWT.

        - `type: optional "federated_identity_actor"`

          default: federated_identity_actor

        - `issuer: string`

        - `subject: string`

        - `audience: optional array of string`

        - `ip_address: optional string or null`

        - `user_agent: optional string or null`

      - `FederatedActor object`

        An external identity asserted by a trusted provider — a cloud-provider
        gateway or a customer-registered federation issuer — acting without an
        Anthropic-provisioned account or service account.

        - `type: optional "federated_actor"`

          default: federated_actor

        - `provider: Aws or Azure or Gcp or Oidc`

          - `Aws object`

            Asserting party: the AWS account the organization is bound to.

            - `type: optional "aws"`

              default: aws

            - `account_id: string`

            - `signed_principal: string`

              The AWS-signed ARN of the IAM principal that requested the token.

          - `Azure object`

            Asserting party: the Azure subscription the organization is bound to.

            - `type: optional "azure"`

              default: azure

            - `subscription_id: string`

          - `Gcp object`

            Asserting party: the GCP project the organization is bound to.

            - `type: optional "gcp"`

              default: gcp

            - `project_number: string`

          - `Oidc object`

            Asserting party: a customer-registered OIDC federation issuer.

            - `type: optional "oidc"`

              default: oidc

            - `issuer: optional string or null`

              The federation issuer's URL. Null when the presented credential failed verification.

        - `ip_address: optional string or null`

        - `subject: optional string or null`

          The provider's verified identifier for the caller; its form depends on the provider.

        - `user_agent: optional string or null`

      - `AttestedDeviceActor object`

        An attested mobile device authenticated via Apple App Attest.

        - `type: optional "attested_device_actor"`

          default: attested_device_actor

        - `external_client_id: string`

        - `kid_hash: string`

        - `ip_address: optional string or null`

        - `user_agent: optional string or null`

    - `group_id: string`

      Tagged ID of the group whose project shares were revoked.

    - `revoked_count: number`

      Number of distinct projects whose share with this group was revoked.

    - `id: optional string`

      Unique identifier for the activity e.g. 'activity_abcd1234'

    - `claude_project_ids: optional array of string`

      Tagged IDs of the projects whose share with this group was revoked.

    - `created_at: optional string`

      When this activity occurred.

      format: date-time

    - `organization_id: optional string or null`

      Organization ID this activity is associated with

    - `organization_uuid: optional string or null`

      Organization UUID where the activity occurred. Null when the activity is not tied to an organization (for example, login and logout events or calls to the Compliance API).

  - `GroupSkillSharesRevoked object`

    An RBAC group's skill shares in one organization were revoked in bulk.

    - `type: optional "group_skill_shares_revoked"`

      default: group_skill_shares_revoked

    - `actor: APIActor or UserActor or UnauthenticatedUserActor or 9 more`

      - `APIActor object`

        - `type: optional "api_actor"`

          default: api_actor

        - `api_key_id: string`

        - `ip_address: string`

        - `user_agent: string`

      - `UserActor object`

        - `type: optional "user_actor"`

          default: user_actor

        - `email_address: string`

          format: email

        - `ip_address: string`

        - `user_agent: string`

        - `user_id: string`

      - `UnauthenticatedUserActor object`

        - `type: optional "unauthenticated_user_actor"`

          default: unauthenticated_user_actor

        - `ip_address: string`

        - `user_agent: string`

        - `unauthenticated_email_address: optional string or null`

          format: email

      - `AnthropicActor object`

        - `type: optional "anthropic_actor"`

          default: anthropic_actor

        - `email_address: optional string or null`

          format: email

      - `SystemActor object`

        Automated background processing performed by Anthropic systems, acting
        without a user or customer credential.

        - `type: optional "system_actor"`

          default: system_actor

        - `service: optional string or null`

          Name of the automated process that performed the action, when known.

      - `AgentActor object`

        An agent acting under its own identity rather than a user's.

        - `type: optional "agent_actor"`

          default: agent_actor

        - `agent_id: string`

          The agent's ID, such as "cagt_01HX...".

      - `AdminAPIKeyActor object`

        - `type: optional "admin_api_key_actor"`

          default: admin_api_key_actor

        - `admin_api_key_id: string`

        - `ip_address: string`

        - `user_agent: string`

      - `ServiceAccountActor object`

        - `type: optional "service_account_actor"`

          default: service_account_actor

        - `ip_address: string`

        - `service_account_id: string`

        - `user_agent: string`

      - `ScimDirectorySyncActor object`

        - `type: optional "scim_directory_sync_actor"`

          default: scim_directory_sync_actor

        - `directory_id: string`

        - `workos_event_id: string`

        - `idp_connection_type: optional string or null`

      - `FederatedIdentityActor object`

        A federated external workload authenticated via a verified OIDC token.

        Carries the verified issuer, subject, and audience claims from the
        presented JWT.

        - `type: optional "federated_identity_actor"`

          default: federated_identity_actor

        - `issuer: string`

        - `subject: string`

        - `audience: optional array of string`

        - `ip_address: optional string or null`

        - `user_agent: optional string or null`

      - `FederatedActor object`

        An external identity asserted by a trusted provider — a cloud-provider
        gateway or a customer-registered federation issuer — acting without an
        Anthropic-provisioned account or service account.

        - `type: optional "federated_actor"`

          default: federated_actor

        - `provider: Aws or Azure or Gcp or Oidc`

          - `Aws object`

            Asserting party: the AWS account the organization is bound to.

            - `type: optional "aws"`

              default: aws

            - `account_id: string`

            - `signed_principal: string`

              The AWS-signed ARN of the IAM principal that requested the token.

          - `Azure object`

            Asserting party: the Azure subscription the organization is bound to.

            - `type: optional "azure"`

              default: azure

            - `subscription_id: string`

          - `Gcp object`

            Asserting party: the GCP project the organization is bound to.

            - `type: optional "gcp"`

              default: gcp

            - `project_number: string`

          - `Oidc object`

            Asserting party: a customer-registered OIDC federation issuer.

            - `type: optional "oidc"`

              default: oidc

            - `issuer: optional string or null`

              The federation issuer's URL. Null when the presented credential failed verification.

        - `ip_address: optional string or null`

        - `subject: optional string or null`

          The provider's verified identifier for the caller; its form depends on the provider.

        - `user_agent: optional string or null`

      - `AttestedDeviceActor object`

        An attested mobile device authenticated via Apple App Attest.

        - `type: optional "attested_device_actor"`

          default: attested_device_actor

        - `external_client_id: string`

        - `kid_hash: string`

        - `ip_address: optional string or null`

        - `user_agent: optional string or null`

    - `group_id: string`

      Tagged ID of the group whose skill shares were revoked.

    - `revoked_count: number`

      Number of distinct skills and plugins whose share with this group was revoked: the combined size of `skill_ids` and `plugin_ids`.

    - `id: optional string`

      Unique identifier for the activity e.g. 'activity_abcd1234'

    - `created_at: optional string`

      When this activity occurred.

      format: date-time

    - `organization_id: optional string or null`

      Organization ID this activity is associated with

    - `organization_uuid: optional string or null`

      Organization UUID where the activity occurred. Null when the activity is not tied to an organization (for example, login and logout events or calls to the Compliance API).

    - `plugin_ids: optional array of string`

      Tagged IDs of the plugins whose share with this group was revoked.

    - `skill_ids: optional array of string`

      Tagged IDs of the skills whose share with this group was revoked.

  - `GroupUpdated object`

    A group was updated (RBAC admin or SCIM provisioning).

    - `type: optional "group_updated"`

      default: group_updated

    - `actor: APIActor or UserActor or UnauthenticatedUserActor or 9 more`

      - `APIActor object`

        - `type: optional "api_actor"`

          default: api_actor

        - `api_key_id: string`

        - `ip_address: string`

        - `user_agent: string`

      - `UserActor object`

        - `type: optional "user_actor"`

          default: user_actor

        - `email_address: string`

          format: email

        - `ip_address: string`

        - `user_agent: string`

        - `user_id: string`

      - `UnauthenticatedUserActor object`

        - `type: optional "unauthenticated_user_actor"`

          default: unauthenticated_user_actor

        - `ip_address: string`

        - `user_agent: string`

        - `unauthenticated_email_address: optional string or null`

          format: email

      - `AnthropicActor object`

        - `type: optional "anthropic_actor"`

          default: anthropic_actor

        - `email_address: optional string or null`

          format: email

      - `SystemActor object`

        Automated background processing performed by Anthropic systems, acting
        without a user or customer credential.

        - `type: optional "system_actor"`

          default: system_actor

        - `service: optional string or null`

          Name of the automated process that performed the action, when known.

      - `AgentActor object`

        An agent acting under its own identity rather than a user's.

        - `type: optional "agent_actor"`

          default: agent_actor

        - `agent_id: string`

          The agent's ID, such as "cagt_01HX...".

      - `AdminAPIKeyActor object`

        - `type: optional "admin_api_key_actor"`

          default: admin_api_key_actor

        - `admin_api_key_id: string`

        - `ip_address: string`

        - `user_agent: string`

      - `ServiceAccountActor object`

        - `type: optional "service_account_actor"`

          default: service_account_actor

        - `ip_address: string`

        - `service_account_id: string`

        - `user_agent: string`

      - `ScimDirectorySyncActor object`

        - `type: optional "scim_directory_sync_actor"`

          default: scim_directory_sync_actor

        - `directory_id: string`

        - `workos_event_id: string`

        - `idp_connection_type: optional string or null`

      - `FederatedIdentityActor object`

        A federated external workload authenticated via a verified OIDC token.

        Carries the verified issuer, subject, and audience claims from the
        presented JWT.

        - `type: optional "federated_identity_actor"`

          default: federated_identity_actor

        - `issuer: string`

        - `subject: string`

        - `audience: optional array of string`

        - `ip_address: optional string or null`

        - `user_agent: optional string or null`

      - `FederatedActor object`

        An external identity asserted by a trusted provider — a cloud-provider
        gateway or a customer-registered federation issuer — acting without an
        Anthropic-provisioned account or service account.

        - `type: optional "federated_actor"`

          default: federated_actor

        - `provider: Aws or Azure or Gcp or Oidc`

          - `Aws object`

            Asserting party: the AWS account the organization is bound to.

            - `type: optional "aws"`

              default: aws

            - `account_id: string`

            - `signed_principal: string`

              The AWS-signed ARN of the IAM principal that requested the token.

          - `Azure object`

            Asserting party: the Azure subscription the organization is bound to.

            - `type: optional "azure"`

              default: azure

            - `subscription_id: string`

          - `Gcp object`

            Asserting party: the GCP project the organization is bound to.

            - `type: optional "gcp"`

              default: gcp

            - `project_number: string`

          - `Oidc object`

            Asserting party: a customer-registered OIDC federation issuer.

            - `type: optional "oidc"`

              default: oidc

            - `issuer: optional string or null`

              The federation issuer's URL. Null when the presented credential failed verification.

        - `ip_address: optional string or null`

        - `subject: optional string or null`

          The provider's verified identifier for the caller; its form depends on the provider.

        - `user_agent: optional string or null`

      - `AttestedDeviceActor object`

        An attested mobile device authenticated via Apple App Attest.

        - `type: optional "attested_device_actor"`

          default: attested_device_actor

        - `external_client_id: string`

        - `kid_hash: string`

        - `ip_address: optional string or null`

        - `user_agent: optional string or null`

    - `group_id: string`

      Tagged ID of the updated group

    - `id: optional string`

      Unique identifier for the activity e.g. 'activity_abcd1234'

    - `created_at: optional string`

      When this activity occurred.

      format: date-time

    - `organization_id: optional string or null`

      Organization ID this activity is associated with

    - `organization_uuid: optional string or null`

      Organization UUID where the activity occurred. Null when the activity is not tied to an organization (for example, login and logout events or calls to the Compliance API).

  - `GroupViewed object`

    A group was viewed.

    - `type: optional "group_viewed"`

      default: group_viewed

    - `actor: APIActor or UserActor or UnauthenticatedUserActor or 9 more`

      - `APIActor object`

        - `type: optional "api_actor"`

          default: api_actor

        - `api_key_id: string`

        - `ip_address: string`

        - `user_agent: string`

      - `UserActor object`

        - `type: optional "user_actor"`

          default: user_actor

        - `email_address: string`

          format: email

        - `ip_address: string`

        - `user_agent: string`

        - `user_id: string`

      - `UnauthenticatedUserActor object`

        - `type: optional "unauthenticated_user_actor"`

          default: unauthenticated_user_actor

        - `ip_address: string`

        - `user_agent: string`

        - `unauthenticated_email_address: optional string or null`

          format: email

      - `AnthropicActor object`

        - `type: optional "anthropic_actor"`

          default: anthropic_actor

        - `email_address: optional string or null`

          format: email

      - `SystemActor object`

        Automated background processing performed by Anthropic systems, acting
        without a user or customer credential.

        - `type: optional "system_actor"`

          default: system_actor

        - `service: optional string or null`

          Name of the automated process that performed the action, when known.

      - `AgentActor object`

        An agent acting under its own identity rather than a user's.

        - `type: optional "agent_actor"`

          default: agent_actor

        - `agent_id: string`

          The agent's ID, such as "cagt_01HX...".

      - `AdminAPIKeyActor object`

        - `type: optional "admin_api_key_actor"`

          default: admin_api_key_actor

        - `admin_api_key_id: string`

        - `ip_address: string`

        - `user_agent: string`

      - `ServiceAccountActor object`

        - `type: optional "service_account_actor"`

          default: service_account_actor

        - `ip_address: string`

        - `service_account_id: string`

        - `user_agent: string`

      - `ScimDirectorySyncActor object`

        - `type: optional "scim_directory_sync_actor"`

          default: scim_directory_sync_actor

        - `directory_id: string`

        - `workos_event_id: string`

        - `idp_connection_type: optional string or null`

      - `FederatedIdentityActor object`

        A federated external workload authenticated via a verified OIDC token.

        Carries the verified issuer, subject, and audience claims from the
        presented JWT.

        - `type: optional "federated_identity_actor"`

          default: federated_identity_actor

        - `issuer: string`

        - `subject: string`

        - `audience: optional array of string`

        - `ip_address: optional string or null`

        - `user_agent: optional string or null`

      - `FederatedActor object`

        An external identity asserted by a trusted provider — a cloud-provider
        gateway or a customer-registered federation issuer — acting without an
        Anthropic-provisioned account or service account.

        - `type: optional "federated_actor"`

          default: federated_actor

        - `provider: Aws or Azure or Gcp or Oidc`

          - `Aws object`

            Asserting party: the AWS account the organization is bound to.

            - `type: optional "aws"`

              default: aws

            - `account_id: string`

            - `signed_principal: string`

              The AWS-signed ARN of the IAM principal that requested the token.

          - `Azure object`

            Asserting party: the Azure subscription the organization is bound to.

            - `type: optional "azure"`

              default: azure

            - `subscription_id: string`

          - `Gcp object`

            Asserting party: the GCP project the organization is bound to.

            - `type: optional "gcp"`

              default: gcp

            - `project_number: string`

          - `Oidc object`

            Asserting party: a customer-registered OIDC federation issuer.

            - `type: optional "oidc"`

              default: oidc

            - `issuer: optional string or null`

              The federation issuer's URL. Null when the presented credential failed verification.

        - `ip_address: optional string or null`

        - `subject: optional string or null`

          The provider's verified identifier for the caller; its form depends on the provider.

        - `user_agent: optional string or null`

      - `AttestedDeviceActor object`

        An attested mobile device authenticated via Apple App Attest.

        - `type: optional "attested_device_actor"`

          default: attested_device_actor

        - `external_client_id: string`

        - `kid_hash: string`

        - `ip_address: optional string or null`

        - `user_agent: optional string or null`

    - `group_id: string`

      Tagged ID of the viewed group

    - `id: optional string`

      Unique identifier for the activity e.g. 'activity_abcd1234'

    - `created_at: optional string`

      When this activity occurred.

      format: date-time

    - `organization_id: optional string or null`

      Organization ID this activity is associated with

    - `organization_uuid: optional string or null`

      Organization UUID where the activity occurred. Null when the activity is not tied to an organization (for example, login and logout events or calls to the Compliance API).

  - `GroupVisibilityUpdated object`

    An RBAC group's visibility policy was updated.

    - `type: optional "group_visibility_updated"`

      default: group_visibility_updated

    - `actor: APIActor or UserActor or UnauthenticatedUserActor or 9 more`

      - `APIActor object`

        - `type: optional "api_actor"`

          default: api_actor

        - `api_key_id: string`

        - `ip_address: string`

        - `user_agent: string`

      - `UserActor object`

        - `type: optional "user_actor"`

          default: user_actor

        - `email_address: string`

          format: email

        - `ip_address: string`

        - `user_agent: string`

        - `user_id: string`

      - `UnauthenticatedUserActor object`

        - `type: optional "unauthenticated_user_actor"`

          default: unauthenticated_user_actor

        - `ip_address: string`

        - `user_agent: string`

        - `unauthenticated_email_address: optional string or null`

          format: email

      - `AnthropicActor object`

        - `type: optional "anthropic_actor"`

          default: anthropic_actor

        - `email_address: optional string or null`

          format: email

      - `SystemActor object`

        Automated background processing performed by Anthropic systems, acting
        without a user or customer credential.

        - `type: optional "system_actor"`

          default: system_actor

        - `service: optional string or null`

          Name of the automated process that performed the action, when known.

      - `AgentActor object`

        An agent acting under its own identity rather than a user's.

        - `type: optional "agent_actor"`

          default: agent_actor

        - `agent_id: string`

          The agent's ID, such as "cagt_01HX...".

      - `AdminAPIKeyActor object`

        - `type: optional "admin_api_key_actor"`

          default: admin_api_key_actor

        - `admin_api_key_id: string`

        - `ip_address: string`

        - `user_agent: string`

      - `ServiceAccountActor object`

        - `type: optional "service_account_actor"`

          default: service_account_actor

        - `ip_address: string`

        - `service_account_id: string`

        - `user_agent: string`

      - `ScimDirectorySyncActor object`

        - `type: optional "scim_directory_sync_actor"`

          default: scim_directory_sync_actor

        - `directory_id: string`

        - `workos_event_id: string`

        - `idp_connection_type: optional string or null`

      - `FederatedIdentityActor object`

        A federated external workload authenticated via a verified OIDC token.

        Carries the verified issuer, subject, and audience claims from the
        presented JWT.

        - `type: optional "federated_identity_actor"`

          default: federated_identity_actor

        - `issuer: string`

        - `subject: string`

        - `audience: optional array of string`

        - `ip_address: optional string or null`

        - `user_agent: optional string or null`

      - `FederatedActor object`

        An external identity asserted by a trusted provider — a cloud-provider
        gateway or a customer-registered federation issuer — acting without an
        Anthropic-provisioned account or service account.

        - `type: optional "federated_actor"`

          default: federated_actor

        - `provider: Aws or Azure or Gcp or Oidc`

          - `Aws object`

            Asserting party: the AWS account the organization is bound to.

            - `type: optional "aws"`

              default: aws

            - `account_id: string`

            - `signed_principal: string`

              The AWS-signed ARN of the IAM principal that requested the token.

          - `Azure object`

            Asserting party: the Azure subscription the organization is bound to.

            - `type: optional "azure"`

              default: azure

            - `subscription_id: string`

          - `Gcp object`

            Asserting party: the GCP project the organization is bound to.

            - `type: optional "gcp"`

              default: gcp

            - `project_number: string`

          - `Oidc object`

            Asserting party: a customer-registered OIDC federation issuer.

            - `type: optional "oidc"`

              default: oidc

            - `issuer: optional string or null`

              The federation issuer's URL. Null when the presented credential failed verification.

        - `ip_address: optional string or null`

        - `subject: optional string or null`

          The provider's verified identifier for the caller; its form depends on the provider.

        - `user_agent: optional string or null`

      - `AttestedDeviceActor object`

        An attested mobile device authenticated via Apple App Attest.

        - `type: optional "attested_device_actor"`

          default: attested_device_actor

        - `external_client_id: string`

        - `kid_hash: string`

        - `ip_address: optional string or null`

        - `user_agent: optional string or null`

    - `group_id: string`

      Tagged ID of the group whose visibility policy was updated.

    - `id: optional string`

      Unique identifier for the activity e.g. 'activity_abcd1234'

    - `created_at: optional string`

      When this activity occurred.

      format: date-time

    - `organization_id: optional string or null`

      Organization ID this activity is associated with

    - `organization_uuid: optional string or null`

      Organization UUID where the activity occurred. Null when the activity is not tied to an organization (for example, login and logout events or calls to the Compliance API).

    - `policies: optional array of object`

      The group's visibility policy after this update.

      - `audience: "everyone" or "members" or "none" or "unspecified"`

        The audience granted this visibility facet.

        - `"everyone"`

        - `"members"`

        - `"none"`

        - `"unspecified"`

      - `visibility_type: "discover" or "share_with" or "unspecified" or "view_members"`

        The visibility facet this entry grants.

        - `"discover"`

        - `"share_with"`

        - `"unspecified"`

        - `"view_members"`

    - `previous_policies: optional array of object`

      The group's visibility policy before this update.

      - `audience: "everyone" or "members" or "none" or "unspecified"`

        The audience granted this visibility facet.

        - `"everyone"`

        - `"members"`

        - `"none"`

        - `"unspecified"`

      - `visibility_type: "discover" or "share_with" or "unspecified" or "view_members"`

        The visibility facet this entry grants.

        - `"discover"`

        - `"share_with"`

        - `"unspecified"`

        - `"view_members"`

  - `InferenceHooksCircuitBreakerTripped object`

    The organization's Inference hooks circuit breaker tripped automatically: calls to the organization's Inference hooks endpoint crossed a failure threshold, and inspection was suspended to protect live traffic. While tripped, requests are handled according to the organization's failure handling setting — allowed through uninspected (fail open) or rejected (fail closed) — and no per-request Inference hooks activities are recorded. Inspection turns back on by itself once the organization's Inference hooks endpoint returns a valid allow or deny answer to Anthropic's test request again, at least 3 minutes after the trip. An administrator can also end the tripped state by re-enabling Inference hooks inspection. If an administrator saves the Inference hooks settings after the trip (even without changing anything) or generates a new signing secret, inspection no longer turns back on by itself and stays off until an administrator re-enables it.

    - `type: optional "inference_hooks_circuit_breaker_tripped"`

      default: inference_hooks_circuit_breaker_tripped

    - `actor: APIActor or UserActor or UnauthenticatedUserActor or 9 more`

      - `APIActor object`

        - `type: optional "api_actor"`

          default: api_actor

        - `api_key_id: string`

        - `ip_address: string`

        - `user_agent: string`

      - `UserActor object`

        - `type: optional "user_actor"`

          default: user_actor

        - `email_address: string`

          format: email

        - `ip_address: string`

        - `user_agent: string`

        - `user_id: string`

      - `UnauthenticatedUserActor object`

        - `type: optional "unauthenticated_user_actor"`

          default: unauthenticated_user_actor

        - `ip_address: string`

        - `user_agent: string`

        - `unauthenticated_email_address: optional string or null`

          format: email

      - `AnthropicActor object`

        - `type: optional "anthropic_actor"`

          default: anthropic_actor

        - `email_address: optional string or null`

          format: email

      - `SystemActor object`

        Automated background processing performed by Anthropic systems, acting
        without a user or customer credential.

        - `type: optional "system_actor"`

          default: system_actor

        - `service: optional string or null`

          Name of the automated process that performed the action, when known.

      - `AgentActor object`

        An agent acting under its own identity rather than a user's.

        - `type: optional "agent_actor"`

          default: agent_actor

        - `agent_id: string`

          The agent's ID, such as "cagt_01HX...".

      - `AdminAPIKeyActor object`

        - `type: optional "admin_api_key_actor"`

          default: admin_api_key_actor

        - `admin_api_key_id: string`

        - `ip_address: string`

        - `user_agent: string`

      - `ServiceAccountActor object`

        - `type: optional "service_account_actor"`

          default: service_account_actor

        - `ip_address: string`

        - `service_account_id: string`

        - `user_agent: string`

      - `ScimDirectorySyncActor object`

        - `type: optional "scim_directory_sync_actor"`

          default: scim_directory_sync_actor

        - `directory_id: string`

        - `workos_event_id: string`

        - `idp_connection_type: optional string or null`

      - `FederatedIdentityActor object`

        A federated external workload authenticated via a verified OIDC token.

        Carries the verified issuer, subject, and audience claims from the
        presented JWT.

        - `type: optional "federated_identity_actor"`

          default: federated_identity_actor

        - `issuer: string`

        - `subject: string`

        - `audience: optional array of string`

        - `ip_address: optional string or null`

        - `user_agent: optional string or null`

      - `FederatedActor object`

        An external identity asserted by a trusted provider — a cloud-provider
        gateway or a customer-registered federation issuer — acting without an
        Anthropic-provisioned account or service account.

        - `type: optional "federated_actor"`

          default: federated_actor

        - `provider: Aws or Azure or Gcp or Oidc`

          - `Aws object`

            Asserting party: the AWS account the organization is bound to.

            - `type: optional "aws"`

              default: aws

            - `account_id: string`

            - `signed_principal: string`

              The AWS-signed ARN of the IAM principal that requested the token.

          - `Azure object`

            Asserting party: the Azure subscription the organization is bound to.

            - `type: optional "azure"`

              default: azure

            - `subscription_id: string`

          - `Gcp object`

            Asserting party: the GCP project the organization is bound to.

            - `type: optional "gcp"`

              default: gcp

            - `project_number: string`

          - `Oidc object`

            Asserting party: a customer-registered OIDC federation issuer.

            - `type: optional "oidc"`

              default: oidc

            - `issuer: optional string or null`

              The federation issuer's URL. Null when the presented credential failed verification.

        - `ip_address: optional string or null`

        - `subject: optional string or null`

          The provider's verified identifier for the caller; its form depends on the provider.

        - `user_agent: optional string or null`

      - `AttestedDeviceActor object`

        An attested mobile device authenticated via Apple App Attest.

        - `type: optional "attested_device_actor"`

          default: attested_device_actor

        - `external_client_id: string`

        - `kid_hash: string`

        - `ip_address: optional string or null`

        - `user_agent: optional string or null`

    - `fail_mode: string`

      The failure handling in effect when the breaker tripped: "fail_open" (requests proceed uninspected) or "fail_closed" (requests are rejected).

    - `trigger_reason: string`

      The kind of failure that crossed the threshold. Currently always "webhook_error": repeated failures of calls to the organization's Inference hooks endpoint.

    - `id: optional string`

      Unique identifier for the activity e.g. 'activity_abcd1234'

    - `created_at: optional string`

      When this activity occurred.

      format: date-time

    - `organization_id: optional string or null`

      Organization ID this activity is associated with

    - `organization_uuid: optional string or null`

      Organization UUID where the activity occurred. Null when the activity is not tied to an organization (for example, login and logout events or calls to the Compliance API).

    - `surface: optional string or null`

      The product surface of the request whose failure tripped the breaker, e.g. "claude-ai" or "claude-code".

  - `InferenceHooksRequestDenied object`

    Inference hooks inspection denied a request. The request was blocked.

    - `type: optional "inference_hooks_request_denied"`

      default: inference_hooks_request_denied

    - `actor: APIActor or UserActor or UnauthenticatedUserActor or 9 more`

      - `APIActor object`

        - `type: optional "api_actor"`

          default: api_actor

        - `api_key_id: string`

        - `ip_address: string`

        - `user_agent: string`

      - `UserActor object`

        - `type: optional "user_actor"`

          default: user_actor

        - `email_address: string`

          format: email

        - `ip_address: string`

        - `user_agent: string`

        - `user_id: string`

      - `UnauthenticatedUserActor object`

        - `type: optional "unauthenticated_user_actor"`

          default: unauthenticated_user_actor

        - `ip_address: string`

        - `user_agent: string`

        - `unauthenticated_email_address: optional string or null`

          format: email

      - `AnthropicActor object`

        - `type: optional "anthropic_actor"`

          default: anthropic_actor

        - `email_address: optional string or null`

          format: email

      - `SystemActor object`

        Automated background processing performed by Anthropic systems, acting
        without a user or customer credential.

        - `type: optional "system_actor"`

          default: system_actor

        - `service: optional string or null`

          Name of the automated process that performed the action, when known.

      - `AgentActor object`

        An agent acting under its own identity rather than a user's.

        - `type: optional "agent_actor"`

          default: agent_actor

        - `agent_id: string`

          The agent's ID, such as "cagt_01HX...".

      - `AdminAPIKeyActor object`

        - `type: optional "admin_api_key_actor"`

          default: admin_api_key_actor

        - `admin_api_key_id: string`

        - `ip_address: string`

        - `user_agent: string`

      - `ServiceAccountActor object`

        - `type: optional "service_account_actor"`

          default: service_account_actor

        - `ip_address: string`

        - `service_account_id: string`

        - `user_agent: string`

      - `ScimDirectorySyncActor object`

        - `type: optional "scim_directory_sync_actor"`

          default: scim_directory_sync_actor

        - `directory_id: string`

        - `workos_event_id: string`

        - `idp_connection_type: optional string or null`

      - `FederatedIdentityActor object`

        A federated external workload authenticated via a verified OIDC token.

        Carries the verified issuer, subject, and audience claims from the
        presented JWT.

        - `type: optional "federated_identity_actor"`

          default: federated_identity_actor

        - `issuer: string`

        - `subject: string`

        - `audience: optional array of string`

        - `ip_address: optional string or null`

        - `user_agent: optional string or null`

      - `FederatedActor object`

        An external identity asserted by a trusted provider — a cloud-provider
        gateway or a customer-registered federation issuer — acting without an
        Anthropic-provisioned account or service account.

        - `type: optional "federated_actor"`

          default: federated_actor

        - `provider: Aws or Azure or Gcp or Oidc`

          - `Aws object`

            Asserting party: the AWS account the organization is bound to.

            - `type: optional "aws"`

              default: aws

            - `account_id: string`

            - `signed_principal: string`

              The AWS-signed ARN of the IAM principal that requested the token.

          - `Azure object`

            Asserting party: the Azure subscription the organization is bound to.

            - `type: optional "azure"`

              default: azure

            - `subscription_id: string`

          - `Gcp object`

            Asserting party: the GCP project the organization is bound to.

            - `type: optional "gcp"`

              default: gcp

            - `project_number: string`

          - `Oidc object`

            Asserting party: a customer-registered OIDC federation issuer.

            - `type: optional "oidc"`

              default: oidc

            - `issuer: optional string or null`

              The federation issuer's URL. Null when the presented credential failed verification.

        - `ip_address: optional string or null`

        - `subject: optional string or null`

          The provider's verified identifier for the caller; its form depends on the provider.

        - `user_agent: optional string or null`

      - `AttestedDeviceActor object`

        An attested mobile device authenticated via Apple App Attest.

        - `type: optional "attested_device_actor"`

          default: attested_device_actor

        - `external_client_id: string`

        - `kid_hash: string`

        - `ip_address: optional string or null`

        - `user_agent: optional string or null`

    - `id: optional string`

      Unique identifier for the activity e.g. 'activity_abcd1234'

    - `conversation_id: optional string or null`

      The conversation the denied request belonged to, when available. The identifier format depends on `surface`.

    - `created_at: optional string`

      When this activity occurred.

      format: date-time

    - `event: optional string or null`

      Which hook event the Inference hooks endpoint denied, the same value it received as `type`: "prompt" (the request's prompt, inspected before the model ran), "tool_call" (the tool calls in a model response, inspected before any of them ran) or "file" (an uploaded file, inspected before it was stored). Absent means "prompt".

    - `organization_id: optional string or null`

      Organization ID this activity is associated with

    - `organization_uuid: optional string or null`

      Organization UUID where the activity occurred. Null when the activity is not tied to an organization (for example, login and logout events or calls to the Compliance API).

    - `reference_id: optional string or null`

      The Inference hooks endpoint's own identifier for this scan, when it returned one — lets this denial be matched to the corresponding record in the inspection provider's console.

    - `request_id: optional string or null`

      Anthropic's identifier for the denied request — the same value sent to the Inference hooks endpoint as `request_id`.

    - `surface: optional string or null`

      The product surface the request came from, e.g. "claude-ai" or "claude-code".

  - `InferenceHooksRequestFailedOpen object`

    A request proceeded without Inference hooks inspection because a verdict could not be obtained and the organization's Inference hooks configuration is set to fail open.

    - `type: optional "inference_hooks_request_failed_open"`

      default: inference_hooks_request_failed_open

    - `actor: APIActor or UserActor or UnauthenticatedUserActor or 9 more`

      - `APIActor object`

        - `type: optional "api_actor"`

          default: api_actor

        - `api_key_id: string`

        - `ip_address: string`

        - `user_agent: string`

      - `UserActor object`

        - `type: optional "user_actor"`

          default: user_actor

        - `email_address: string`

          format: email

        - `ip_address: string`

        - `user_agent: string`

        - `user_id: string`

      - `UnauthenticatedUserActor object`

        - `type: optional "unauthenticated_user_actor"`

          default: unauthenticated_user_actor

        - `ip_address: string`

        - `user_agent: string`

        - `unauthenticated_email_address: optional string or null`

          format: email

      - `AnthropicActor object`

        - `type: optional "anthropic_actor"`

          default: anthropic_actor

        - `email_address: optional string or null`

          format: email

      - `SystemActor object`

        Automated background processing performed by Anthropic systems, acting
        without a user or customer credential.

        - `type: optional "system_actor"`

          default: system_actor

        - `service: optional string or null`

          Name of the automated process that performed the action, when known.

      - `AgentActor object`

        An agent acting under its own identity rather than a user's.

        - `type: optional "agent_actor"`

          default: agent_actor

        - `agent_id: string`

          The agent's ID, such as "cagt_01HX...".

      - `AdminAPIKeyActor object`

        - `type: optional "admin_api_key_actor"`

          default: admin_api_key_actor

        - `admin_api_key_id: string`

        - `ip_address: string`

        - `user_agent: string`

      - `ServiceAccountActor object`

        - `type: optional "service_account_actor"`

          default: service_account_actor

        - `ip_address: string`

        - `service_account_id: string`

        - `user_agent: string`

      - `ScimDirectorySyncActor object`

        - `type: optional "scim_directory_sync_actor"`

          default: scim_directory_sync_actor

        - `directory_id: string`

        - `workos_event_id: string`

        - `idp_connection_type: optional string or null`

      - `FederatedIdentityActor object`

        A federated external workload authenticated via a verified OIDC token.

        Carries the verified issuer, subject, and audience claims from the
        presented JWT.

        - `type: optional "federated_identity_actor"`

          default: federated_identity_actor

        - `issuer: string`

        - `subject: string`

        - `audience: optional array of string`

        - `ip_address: optional string or null`

        - `user_agent: optional string or null`

      - `FederatedActor object`

        An external identity asserted by a trusted provider — a cloud-provider
        gateway or a customer-registered federation issuer — acting without an
        Anthropic-provisioned account or service account.

        - `type: optional "federated_actor"`

          default: federated_actor

        - `provider: Aws or Azure or Gcp or Oidc`

          - `Aws object`

            Asserting party: the AWS account the organization is bound to.

            - `type: optional "aws"`

              default: aws

            - `account_id: string`

            - `signed_principal: string`

              The AWS-signed ARN of the IAM principal that requested the token.

          - `Azure object`

            Asserting party: the Azure subscription the organization is bound to.

            - `type: optional "azure"`

              default: azure

            - `subscription_id: string`

          - `Gcp object`

            Asserting party: the GCP project the organization is bound to.

            - `type: optional "gcp"`

              default: gcp

            - `project_number: string`

          - `Oidc object`

            Asserting party: a customer-registered OIDC federation issuer.

            - `type: optional "oidc"`

              default: oidc

            - `issuer: optional string or null`

              The federation issuer's URL. Null when the presented credential failed verification.

        - `ip_address: optional string or null`

        - `subject: optional string or null`

          The provider's verified identifier for the caller; its form depends on the provider.

        - `user_agent: optional string or null`

      - `AttestedDeviceActor object`

        An attested mobile device authenticated via Apple App Attest.

        - `type: optional "attested_device_actor"`

          default: attested_device_actor

        - `external_client_id: string`

        - `kid_hash: string`

        - `ip_address: optional string or null`

        - `user_agent: optional string or null`

    - `reason: "endpoint_error" or "endpoint_timeout" or "internal_error" or "unspecified"`

      Why Inference hooks inspection did not return a verdict.

      - `"endpoint_error"`

      - `"endpoint_timeout"`

      - `"internal_error"`

      - `"unspecified"`

    - `id: optional string`

      Unique identifier for the activity e.g. 'activity_abcd1234'

    - `conversation_id: optional string or null`

      The conversation the request belonged to, when available. The identifier format depends on `surface`.

    - `created_at: optional string`

      When this activity occurred.

      format: date-time

    - `event: optional string or null`

      Set to "file" for an uploaded file that went ahead without a verdict, the value a call to the Inference hooks endpoint carries as `type` for a file. Absent means the request's prompt or its tool calls.

    - `organization_id: optional string or null`

      Organization ID this activity is associated with

    - `organization_uuid: optional string or null`

      Organization UUID where the activity occurred. Null when the activity is not tied to an organization (for example, login and logout events or calls to the Compliance API).

    - `request_id: optional string or null`

      Anthropic's identifier for the request that proceeded uninspected. When a call to the Inference hooks endpoint was made for this request, it carried this value as `request_id`.

    - `surface: optional string or null`

      The product surface the request came from, e.g. "claude-ai" or "claude-code".

  - `IntegrationUserConnected object`

    User connected to an integration.

    - `type: optional "integration_user_connected"`

      default: integration_user_connected

    - `actor: APIActor or UserActor or UnauthenticatedUserActor or 9 more`

      - `APIActor object`

        - `type: optional "api_actor"`

          default: api_actor

        - `api_key_id: string`

        - `ip_address: string`

        - `user_agent: string`

      - `UserActor object`

        - `type: optional "user_actor"`

          default: user_actor

        - `email_address: string`

          format: email

        - `ip_address: string`

        - `user_agent: string`

        - `user_id: string`

      - `UnauthenticatedUserActor object`

        - `type: optional "unauthenticated_user_actor"`

          default: unauthenticated_user_actor

        - `ip_address: string`

        - `user_agent: string`

        - `unauthenticated_email_address: optional string or null`

          format: email

      - `AnthropicActor object`

        - `type: optional "anthropic_actor"`

          default: anthropic_actor

        - `email_address: optional string or null`

          format: email

      - `SystemActor object`

        Automated background processing performed by Anthropic systems, acting
        without a user or customer credential.

        - `type: optional "system_actor"`

          default: system_actor

        - `service: optional string or null`

          Name of the automated process that performed the action, when known.

      - `AgentActor object`

        An agent acting under its own identity rather than a user's.

        - `type: optional "agent_actor"`

          default: agent_actor

        - `agent_id: string`

          The agent's ID, such as "cagt_01HX...".

      - `AdminAPIKeyActor object`

        - `type: optional "admin_api_key_actor"`

          default: admin_api_key_actor

        - `admin_api_key_id: string`

        - `ip_address: string`

        - `user_agent: string`

      - `ServiceAccountActor object`

        - `type: optional "service_account_actor"`

          default: service_account_actor

        - `ip_address: string`

        - `service_account_id: string`

        - `user_agent: string`

      - `ScimDirectorySyncActor object`

        - `type: optional "scim_directory_sync_actor"`

          default: scim_directory_sync_actor

        - `directory_id: string`

        - `workos_event_id: string`

        - `idp_connection_type: optional string or null`

      - `FederatedIdentityActor object`

        A federated external workload authenticated via a verified OIDC token.

        Carries the verified issuer, subject, and audience claims from the
        presented JWT.

        - `type: optional "federated_identity_actor"`

          default: federated_identity_actor

        - `issuer: string`

        - `subject: string`

        - `audience: optional array of string`

        - `ip_address: optional string or null`

        - `user_agent: optional string or null`

      - `FederatedActor object`

        An external identity asserted by a trusted provider — a cloud-provider
        gateway or a customer-registered federation issuer — acting without an
        Anthropic-provisioned account or service account.

        - `type: optional "federated_actor"`

          default: federated_actor

        - `provider: Aws or Azure or Gcp or Oidc`

          - `Aws object`

            Asserting party: the AWS account the organization is bound to.

            - `type: optional "aws"`

              default: aws

            - `account_id: string`

            - `signed_principal: string`

              The AWS-signed ARN of the IAM principal that requested the token.

          - `Azure object`

            Asserting party: the Azure subscription the organization is bound to.

            - `type: optional "azure"`

              default: azure

            - `subscription_id: string`

          - `Gcp object`

            Asserting party: the GCP project the organization is bound to.

            - `type: optional "gcp"`

              default: gcp

            - `project_number: string`

          - `Oidc object`

            Asserting party: a customer-registered OIDC federation issuer.

            - `type: optional "oidc"`

              default: oidc

            - `issuer: optional string or null`

              The federation issuer's URL. Null when the presented credential failed verification.

        - `ip_address: optional string or null`

        - `subject: optional string or null`

          The provider's verified identifier for the caller; its form depends on the provider.

        - `user_agent: optional string or null`

      - `AttestedDeviceActor object`

        An attested mobile device authenticated via Apple App Attest.

        - `type: optional "attested_device_actor"`

          default: attested_device_actor

        - `external_client_id: string`

        - `kid_hash: string`

        - `ip_address: optional string or null`

        - `user_agent: optional string or null`

    - `id: optional string`

      Unique identifier for the activity e.g. 'activity_abcd1234'

    - `created_at: optional string`

      When this activity occurred.

      format: date-time

    - `integration_type: optional string or null`

      The kind of integration the user connected, e.g. "github", "gdrive", "slack", or "mcp" for a remote MCP server.

    - `mcp_server_id: optional string or null`

      ID of the connected remote MCP server, when the integration is a remote MCP server.

    - `mcp_server_name: optional string or null`

      Display name of the connected remote MCP server, when the integration is a remote MCP server.

    - `organization_id: optional string or null`

      Organization ID this activity is associated with

    - `organization_uuid: optional string or null`

      Organization UUID where the activity occurred. Null when the activity is not tied to an organization (for example, login and logout events or calls to the Compliance API).

    - `token_vault_connect_mode: optional string or null`

      How a token vault credential sign-in was completed: "authorization_server" for a sign-in at an administrator-provided authorization server, or "mcp_server" for a sign-in at a tool server the organization has not registered as a connector.

  - `IntegrationUserDisconnected object`

    User disconnected from an integration.

    - `type: optional "integration_user_disconnected"`

      default: integration_user_disconnected

    - `actor: APIActor or UserActor or UnauthenticatedUserActor or 9 more`

      - `APIActor object`

        - `type: optional "api_actor"`

          default: api_actor

        - `api_key_id: string`

        - `ip_address: string`

        - `user_agent: string`

      - `UserActor object`

        - `type: optional "user_actor"`

          default: user_actor

        - `email_address: string`

          format: email

        - `ip_address: string`

        - `user_agent: string`

        - `user_id: string`

      - `UnauthenticatedUserActor object`

        - `type: optional "unauthenticated_user_actor"`

          default: unauthenticated_user_actor

        - `ip_address: string`

        - `user_agent: string`

        - `unauthenticated_email_address: optional string or null`

          format: email

      - `AnthropicActor object`

        - `type: optional "anthropic_actor"`

          default: anthropic_actor

        - `email_address: optional string or null`

          format: email

      - `SystemActor object`

        Automated background processing performed by Anthropic systems, acting
        without a user or customer credential.

        - `type: optional "system_actor"`

          default: system_actor

        - `service: optional string or null`

          Name of the automated process that performed the action, when known.

      - `AgentActor object`

        An agent acting under its own identity rather than a user's.

        - `type: optional "agent_actor"`

          default: agent_actor

        - `agent_id: string`

          The agent's ID, such as "cagt_01HX...".

      - `AdminAPIKeyActor object`

        - `type: optional "admin_api_key_actor"`

          default: admin_api_key_actor

        - `admin_api_key_id: string`

        - `ip_address: string`

        - `user_agent: string`

      - `ServiceAccountActor object`

        - `type: optional "service_account_actor"`

          default: service_account_actor

        - `ip_address: string`

        - `service_account_id: string`

        - `user_agent: string`

      - `ScimDirectorySyncActor object`

        - `type: optional "scim_directory_sync_actor"`

          default: scim_directory_sync_actor

        - `directory_id: string`

        - `workos_event_id: string`

        - `idp_connection_type: optional string or null`

      - `FederatedIdentityActor object`

        A federated external workload authenticated via a verified OIDC token.

        Carries the verified issuer, subject, and audience claims from the
        presented JWT.

        - `type: optional "federated_identity_actor"`

          default: federated_identity_actor

        - `issuer: string`

        - `subject: string`

        - `audience: optional array of string`

        - `ip_address: optional string or null`

        - `user_agent: optional string or null`

      - `FederatedActor object`

        An external identity asserted by a trusted provider — a cloud-provider
        gateway or a customer-registered federation issuer — acting without an
        Anthropic-provisioned account or service account.

        - `type: optional "federated_actor"`

          default: federated_actor

        - `provider: Aws or Azure or Gcp or Oidc`

          - `Aws object`

            Asserting party: the AWS account the organization is bound to.

            - `type: optional "aws"`

              default: aws

            - `account_id: string`

            - `signed_principal: string`

              The AWS-signed ARN of the IAM principal that requested the token.

          - `Azure object`

            Asserting party: the Azure subscription the organization is bound to.

            - `type: optional "azure"`

              default: azure

            - `subscription_id: string`

          - `Gcp object`

            Asserting party: the GCP project the organization is bound to.

            - `type: optional "gcp"`

              default: gcp

            - `project_number: string`

          - `Oidc object`

            Asserting party: a customer-registered OIDC federation issuer.

            - `type: optional "oidc"`

              default: oidc

            - `issuer: optional string or null`

              The federation issuer's URL. Null when the presented credential failed verification.

        - `ip_address: optional string or null`

        - `subject: optional string or null`

          The provider's verified identifier for the caller; its form depends on the provider.

        - `user_agent: optional string or null`

      - `AttestedDeviceActor object`

        An attested mobile device authenticated via Apple App Attest.

        - `type: optional "attested_device_actor"`

          default: attested_device_actor

        - `external_client_id: string`

        - `kid_hash: string`

        - `ip_address: optional string or null`

        - `user_agent: optional string or null`

    - `id: optional string`

      Unique identifier for the activity e.g. 'activity_abcd1234'

    - `created_at: optional string`

      When this activity occurred.

      format: date-time

    - `integration_type: optional string or null`

      The kind of integration the user disconnected, e.g. "github", "gdrive", "slack", or "mcp" for a remote MCP server.

    - `mcp_server_id: optional string or null`

      ID of the disconnected remote MCP server, when the integration is a remote MCP server.

    - `mcp_server_name: optional string or null`

      Display name of the disconnected remote MCP server, when the integration is a remote MCP server.

    - `organization_id: optional string or null`

      Organization ID this activity is associated with

    - `organization_uuid: optional string or null`

      Organization UUID where the activity occurred. Null when the activity is not tied to an organization (for example, login and logout events or calls to the Compliance API).

  - `InvoiceCollectionMethodUpdated object`

    Invoice collection method was changed.

    - `type: optional "invoice_collection_method_updated"`

      default: invoice_collection_method_updated

    - `actor: APIActor or UserActor or UnauthenticatedUserActor or 9 more`

      - `APIActor object`

        - `type: optional "api_actor"`

          default: api_actor

        - `api_key_id: string`

        - `ip_address: string`

        - `user_agent: string`

      - `UserActor object`

        - `type: optional "user_actor"`

          default: user_actor

        - `email_address: string`

          format: email

        - `ip_address: string`

        - `user_agent: string`

        - `user_id: string`

      - `UnauthenticatedUserActor object`

        - `type: optional "unauthenticated_user_actor"`

          default: unauthenticated_user_actor

        - `ip_address: string`

        - `user_agent: string`

        - `unauthenticated_email_address: optional string or null`

          format: email

      - `AnthropicActor object`

        - `type: optional "anthropic_actor"`

          default: anthropic_actor

        - `email_address: optional string or null`

          format: email

      - `SystemActor object`

        Automated background processing performed by Anthropic systems, acting
        without a user or customer credential.

        - `type: optional "system_actor"`

          default: system_actor

        - `service: optional string or null`

          Name of the automated process that performed the action, when known.

      - `AgentActor object`

        An agent acting under its own identity rather than a user's.

        - `type: optional "agent_actor"`

          default: agent_actor

        - `agent_id: string`

          The agent's ID, such as "cagt_01HX...".

      - `AdminAPIKeyActor object`

        - `type: optional "admin_api_key_actor"`

          default: admin_api_key_actor

        - `admin_api_key_id: string`

        - `ip_address: string`

        - `user_agent: string`

      - `ServiceAccountActor object`

        - `type: optional "service_account_actor"`

          default: service_account_actor

        - `ip_address: string`

        - `service_account_id: string`

        - `user_agent: string`

      - `ScimDirectorySyncActor object`

        - `type: optional "scim_directory_sync_actor"`

          default: scim_directory_sync_actor

        - `directory_id: string`

        - `workos_event_id: string`

        - `idp_connection_type: optional string or null`

      - `FederatedIdentityActor object`

        A federated external workload authenticated via a verified OIDC token.

        Carries the verified issuer, subject, and audience claims from the
        presented JWT.

        - `type: optional "federated_identity_actor"`

          default: federated_identity_actor

        - `issuer: string`

        - `subject: string`

        - `audience: optional array of string`

        - `ip_address: optional string or null`

        - `user_agent: optional string or null`

      - `FederatedActor object`

        An external identity asserted by a trusted provider — a cloud-provider
        gateway or a customer-registered federation issuer — acting without an
        Anthropic-provisioned account or service account.

        - `type: optional "federated_actor"`

          default: federated_actor

        - `provider: Aws or Azure or Gcp or Oidc`

          - `Aws object`

            Asserting party: the AWS account the organization is bound to.

            - `type: optional "aws"`

              default: aws

            - `account_id: string`

            - `signed_principal: string`

              The AWS-signed ARN of the IAM principal that requested the token.

          - `Azure object`

            Asserting party: the Azure subscription the organization is bound to.

            - `type: optional "azure"`

              default: azure

            - `subscription_id: string`

          - `Gcp object`

            Asserting party: the GCP project the organization is bound to.

            - `type: optional "gcp"`

              default: gcp

            - `project_number: string`

          - `Oidc object`

            Asserting party: a customer-registered OIDC federation issuer.

            - `type: optional "oidc"`

              default: oidc

            - `issuer: optional string or null`

              The federation issuer's URL. Null when the presented credential failed verification.

        - `ip_address: optional string or null`

        - `subject: optional string or null`

          The provider's verified identifier for the caller; its form depends on the provider.

        - `user_agent: optional string or null`

      - `AttestedDeviceActor object`

        An attested mobile device authenticated via Apple App Attest.

        - `type: optional "attested_device_actor"`

          default: attested_device_actor

        - `external_client_id: string`

        - `kid_hash: string`

        - `ip_address: optional string or null`

        - `user_agent: optional string or null`

    - `id: optional string`

      Unique identifier for the activity e.g. 'activity_abcd1234'

    - `created_at: optional string`

      When this activity occurred.

      format: date-time

    - `new_collection_method: optional string or null`

      New collection method (e.g. charge_automatically, send_invoice).

    - `organization_id: optional string or null`

      Organization ID this activity is associated with

    - `organization_uuid: optional string or null`

      Organization UUID where the activity occurred. Null when the activity is not tied to an organization (for example, login and logout events or calls to the Compliance API).

  - `UserLoggedOut object`

    A user signed out of one or all sessions.

    - `type: optional "user_logged_out"`

      default: user_logged_out

    - `actor: APIActor or UserActor or UnauthenticatedUserActor or 9 more`

      - `APIActor object`

        - `type: optional "api_actor"`

          default: api_actor

        - `api_key_id: string`

        - `ip_address: string`

        - `user_agent: string`

      - `UserActor object`

        - `type: optional "user_actor"`

          default: user_actor

        - `email_address: string`

          format: email

        - `ip_address: string`

        - `user_agent: string`

        - `user_id: string`

      - `UnauthenticatedUserActor object`

        - `type: optional "unauthenticated_user_actor"`

          default: unauthenticated_user_actor

        - `ip_address: string`

        - `user_agent: string`

        - `unauthenticated_email_address: optional string or null`

          format: email

      - `AnthropicActor object`

        - `type: optional "anthropic_actor"`

          default: anthropic_actor

        - `email_address: optional string or null`

          format: email

      - `SystemActor object`

        Automated background processing performed by Anthropic systems, acting
        without a user or customer credential.

        - `type: optional "system_actor"`

          default: system_actor

        - `service: optional string or null`

          Name of the automated process that performed the action, when known.

      - `AgentActor object`

        An agent acting under its own identity rather than a user's.

        - `type: optional "agent_actor"`

          default: agent_actor

        - `agent_id: string`

          The agent's ID, such as "cagt_01HX...".

      - `AdminAPIKeyActor object`

        - `type: optional "admin_api_key_actor"`

          default: admin_api_key_actor

        - `admin_api_key_id: string`

        - `ip_address: string`

        - `user_agent: string`

      - `ServiceAccountActor object`

        - `type: optional "service_account_actor"`

          default: service_account_actor

        - `ip_address: string`

        - `service_account_id: string`

        - `user_agent: string`

      - `ScimDirectorySyncActor object`

        - `type: optional "scim_directory_sync_actor"`

          default: scim_directory_sync_actor

        - `directory_id: string`

        - `workos_event_id: string`

        - `idp_connection_type: optional string or null`

      - `FederatedIdentityActor object`

        A federated external workload authenticated via a verified OIDC token.

        Carries the verified issuer, subject, and audience claims from the
        presented JWT.

        - `type: optional "federated_identity_actor"`

          default: federated_identity_actor

        - `issuer: string`

        - `subject: string`

        - `audience: optional array of string`

        - `ip_address: optional string or null`

        - `user_agent: optional string or null`

      - `FederatedActor object`

        An external identity asserted by a trusted provider — a cloud-provider
        gateway or a customer-registered federation issuer — acting without an
        Anthropic-provisioned account or service account.

        - `type: optional "federated_actor"`

          default: federated_actor

        - `provider: Aws or Azure or Gcp or Oidc`

          - `Aws object`

            Asserting party: the AWS account the organization is bound to.

            - `type: optional "aws"`

              default: aws

            - `account_id: string`

            - `signed_principal: string`

              The AWS-signed ARN of the IAM principal that requested the token.

          - `Azure object`

            Asserting party: the Azure subscription the organization is bound to.

            - `type: optional "azure"`

              default: azure

            - `subscription_id: string`

          - `Gcp object`

            Asserting party: the GCP project the organization is bound to.

            - `type: optional "gcp"`

              default: gcp

            - `project_number: string`

          - `Oidc object`

            Asserting party: a customer-registered OIDC federation issuer.

            - `type: optional "oidc"`

              default: oidc

            - `issuer: optional string or null`

              The federation issuer's URL. Null when the presented credential failed verification.

        - `ip_address: optional string or null`

        - `subject: optional string or null`

          The provider's verified identifier for the caller; its form depends on the provider.

        - `user_agent: optional string or null`

      - `AttestedDeviceActor object`

        An attested mobile device authenticated via Apple App Attest.

        - `type: optional "attested_device_actor"`

          default: attested_device_actor

        - `external_client_id: string`

        - `kid_hash: string`

        - `ip_address: optional string or null`

        - `user_agent: optional string or null`

    - `id: optional string`

      Unique identifier for the activity e.g. 'activity_abcd1234'

    - `created_at: optional string`

      When this activity occurred.

      format: date-time

    - `organization_id: optional string or null`

      Organization ID this activity is associated with

    - `organization_uuid: optional string or null`

      Organization UUID where the activity occurred. Null when the activity is not tied to an organization (for example, login and logout events or calls to the Compliance API).

  - `LtiLaunchInitiated object`

    LTI launch was initiated.

    - `type: optional "lti_launch_initiated"`

      default: lti_launch_initiated

    - `actor: APIActor or UserActor or UnauthenticatedUserActor or 9 more`

      - `APIActor object`

        - `type: optional "api_actor"`

          default: api_actor

        - `api_key_id: string`

        - `ip_address: string`

        - `user_agent: string`

      - `UserActor object`

        - `type: optional "user_actor"`

          default: user_actor

        - `email_address: string`

          format: email

        - `ip_address: string`

        - `user_agent: string`

        - `user_id: string`

      - `UnauthenticatedUserActor object`

        - `type: optional "unauthenticated_user_actor"`

          default: unauthenticated_user_actor

        - `ip_address: string`

        - `user_agent: string`

        - `unauthenticated_email_address: optional string or null`

          format: email

      - `AnthropicActor object`

        - `type: optional "anthropic_actor"`

          default: anthropic_actor

        - `email_address: optional string or null`

          format: email

      - `SystemActor object`

        Automated background processing performed by Anthropic systems, acting
        without a user or customer credential.

        - `type: optional "system_actor"`

          default: system_actor

        - `service: optional string or null`

          Name of the automated process that performed the action, when known.

      - `AgentActor object`

        An agent acting under its own identity rather than a user's.

        - `type: optional "agent_actor"`

          default: agent_actor

        - `agent_id: string`

          The agent's ID, such as "cagt_01HX...".

      - `AdminAPIKeyActor object`

        - `type: optional "admin_api_key_actor"`

          default: admin_api_key_actor

        - `admin_api_key_id: string`

        - `ip_address: string`

        - `user_agent: string`

      - `ServiceAccountActor object`

        - `type: optional "service_account_actor"`

          default: service_account_actor

        - `ip_address: string`

        - `service_account_id: string`

        - `user_agent: string`

      - `ScimDirectorySyncActor object`

        - `type: optional "scim_directory_sync_actor"`

          default: scim_directory_sync_actor

        - `directory_id: string`

        - `workos_event_id: string`

        - `idp_connection_type: optional string or null`

      - `FederatedIdentityActor object`

        A federated external workload authenticated via a verified OIDC token.

        Carries the verified issuer, subject, and audience claims from the
        presented JWT.

        - `type: optional "federated_identity_actor"`

          default: federated_identity_actor

        - `issuer: string`

        - `subject: string`

        - `audience: optional array of string`

        - `ip_address: optional string or null`

        - `user_agent: optional string or null`

      - `FederatedActor object`

        An external identity asserted by a trusted provider — a cloud-provider
        gateway or a customer-registered federation issuer — acting without an
        Anthropic-provisioned account or service account.

        - `type: optional "federated_actor"`

          default: federated_actor

        - `provider: Aws or Azure or Gcp or Oidc`

          - `Aws object`

            Asserting party: the AWS account the organization is bound to.

            - `type: optional "aws"`

              default: aws

            - `account_id: string`

            - `signed_principal: string`

              The AWS-signed ARN of the IAM principal that requested the token.

          - `Azure object`

            Asserting party: the Azure subscription the organization is bound to.

            - `type: optional "azure"`

              default: azure

            - `subscription_id: string`

          - `Gcp object`

            Asserting party: the GCP project the organization is bound to.

            - `type: optional "gcp"`

              default: gcp

            - `project_number: string`

          - `Oidc object`

            Asserting party: a customer-registered OIDC federation issuer.

            - `type: optional "oidc"`

              default: oidc

            - `issuer: optional string or null`

              The federation issuer's URL. Null when the presented credential failed verification.

        - `ip_address: optional string or null`

        - `subject: optional string or null`

          The provider's verified identifier for the caller; its form depends on the provider.

        - `user_agent: optional string or null`

      - `AttestedDeviceActor object`

        An attested mobile device authenticated via Apple App Attest.

        - `type: optional "attested_device_actor"`

          default: attested_device_actor

        - `external_client_id: string`

        - `kid_hash: string`

        - `ip_address: optional string or null`

        - `user_agent: optional string or null`

    - `id: optional string`

      Unique identifier for the activity e.g. 'activity_abcd1234'

    - `created_at: optional string`

      When this activity occurred.

      format: date-time

    - `organization_id: optional string or null`

      Organization ID this activity is associated with

    - `organization_uuid: optional string or null`

      Organization UUID where the activity occurred. Null when the activity is not tied to an organization (for example, login and logout events or calls to the Compliance API).

  - `LtiLaunchSuccess object`

    LTI launch completed successfully.

    - `type: optional "lti_launch_success"`

      default: lti_launch_success

    - `actor: APIActor or UserActor or UnauthenticatedUserActor or 9 more`

      - `APIActor object`

        - `type: optional "api_actor"`

          default: api_actor

        - `api_key_id: string`

        - `ip_address: string`

        - `user_agent: string`

      - `UserActor object`

        - `type: optional "user_actor"`

          default: user_actor

        - `email_address: string`

          format: email

        - `ip_address: string`

        - `user_agent: string`

        - `user_id: string`

      - `UnauthenticatedUserActor object`

        - `type: optional "unauthenticated_user_actor"`

          default: unauthenticated_user_actor

        - `ip_address: string`

        - `user_agent: string`

        - `unauthenticated_email_address: optional string or null`

          format: email

      - `AnthropicActor object`

        - `type: optional "anthropic_actor"`

          default: anthropic_actor

        - `email_address: optional string or null`

          format: email

      - `SystemActor object`

        Automated background processing performed by Anthropic systems, acting
        without a user or customer credential.

        - `type: optional "system_actor"`

          default: system_actor

        - `service: optional string or null`

          Name of the automated process that performed the action, when known.

      - `AgentActor object`

        An agent acting under its own identity rather than a user's.

        - `type: optional "agent_actor"`

          default: agent_actor

        - `agent_id: string`

          The agent's ID, such as "cagt_01HX...".

      - `AdminAPIKeyActor object`

        - `type: optional "admin_api_key_actor"`

          default: admin_api_key_actor

        - `admin_api_key_id: string`

        - `ip_address: string`

        - `user_agent: string`

      - `ServiceAccountActor object`

        - `type: optional "service_account_actor"`

          default: service_account_actor

        - `ip_address: string`

        - `service_account_id: string`

        - `user_agent: string`

      - `ScimDirectorySyncActor object`

        - `type: optional "scim_directory_sync_actor"`

          default: scim_directory_sync_actor

        - `directory_id: string`

        - `workos_event_id: string`

        - `idp_connection_type: optional string or null`

      - `FederatedIdentityActor object`

        A federated external workload authenticated via a verified OIDC token.

        Carries the verified issuer, subject, and audience claims from the
        presented JWT.

        - `type: optional "federated_identity_actor"`

          default: federated_identity_actor

        - `issuer: string`

        - `subject: string`

        - `audience: optional array of string`

        - `ip_address: optional string or null`

        - `user_agent: optional string or null`

      - `FederatedActor object`

        An external identity asserted by a trusted provider — a cloud-provider
        gateway or a customer-registered federation issuer — acting without an
        Anthropic-provisioned account or service account.

        - `type: optional "federated_actor"`

          default: federated_actor

        - `provider: Aws or Azure or Gcp or Oidc`

          - `Aws object`

            Asserting party: the AWS account the organization is bound to.

            - `type: optional "aws"`

              default: aws

            - `account_id: string`

            - `signed_principal: string`

              The AWS-signed ARN of the IAM principal that requested the token.

          - `Azure object`

            Asserting party: the Azure subscription the organization is bound to.

            - `type: optional "azure"`

              default: azure

            - `subscription_id: string`

          - `Gcp object`

            Asserting party: the GCP project the organization is bound to.

            - `type: optional "gcp"`

              default: gcp

            - `project_number: string`

          - `Oidc object`

            Asserting party: a customer-registered OIDC federation issuer.

            - `type: optional "oidc"`

              default: oidc

            - `issuer: optional string or null`

              The federation issuer's URL. Null when the presented credential failed verification.

        - `ip_address: optional string or null`

        - `subject: optional string or null`

          The provider's verified identifier for the caller; its form depends on the provider.

        - `user_agent: optional string or null`

      - `AttestedDeviceActor object`

        An attested mobile device authenticated via Apple App Attest.

        - `type: optional "attested_device_actor"`

          default: attested_device_actor

        - `external_client_id: string`

        - `kid_hash: string`

        - `ip_address: optional string or null`

        - `user_agent: optional string or null`

    - `id: optional string`

      Unique identifier for the activity e.g. 'activity_abcd1234'

    - `created_at: optional string`

      When this activity occurred.

      format: date-time

    - `organization_id: optional string or null`

      Organization ID this activity is associated with

    - `organization_uuid: optional string or null`

      Organization UUID where the activity occurred. Null when the activity is not tied to an organization (for example, login and logout events or calls to the Compliance API).

  - `LtiPlatformCreated object`

    Anthropic staff created an LTI platform integration on behalf of an org.

    - `type: optional "lti_platform_created"`

      default: lti_platform_created

    - `actor: APIActor or UserActor or UnauthenticatedUserActor or 9 more`

      - `APIActor object`

        - `type: optional "api_actor"`

          default: api_actor

        - `api_key_id: string`

        - `ip_address: string`

        - `user_agent: string`

      - `UserActor object`

        - `type: optional "user_actor"`

          default: user_actor

        - `email_address: string`

          format: email

        - `ip_address: string`

        - `user_agent: string`

        - `user_id: string`

      - `UnauthenticatedUserActor object`

        - `type: optional "unauthenticated_user_actor"`

          default: unauthenticated_user_actor

        - `ip_address: string`

        - `user_agent: string`

        - `unauthenticated_email_address: optional string or null`

          format: email

      - `AnthropicActor object`

        - `type: optional "anthropic_actor"`

          default: anthropic_actor

        - `email_address: optional string or null`

          format: email

      - `SystemActor object`

        Automated background processing performed by Anthropic systems, acting
        without a user or customer credential.

        - `type: optional "system_actor"`

          default: system_actor

        - `service: optional string or null`

          Name of the automated process that performed the action, when known.

      - `AgentActor object`

        An agent acting under its own identity rather than a user's.

        - `type: optional "agent_actor"`

          default: agent_actor

        - `agent_id: string`

          The agent's ID, such as "cagt_01HX...".

      - `AdminAPIKeyActor object`

        - `type: optional "admin_api_key_actor"`

          default: admin_api_key_actor

        - `admin_api_key_id: string`

        - `ip_address: string`

        - `user_agent: string`

      - `ServiceAccountActor object`

        - `type: optional "service_account_actor"`

          default: service_account_actor

        - `ip_address: string`

        - `service_account_id: string`

        - `user_agent: string`

      - `ScimDirectorySyncActor object`

        - `type: optional "scim_directory_sync_actor"`

          default: scim_directory_sync_actor

        - `directory_id: string`

        - `workos_event_id: string`

        - `idp_connection_type: optional string or null`

      - `FederatedIdentityActor object`

        A federated external workload authenticated via a verified OIDC token.

        Carries the verified issuer, subject, and audience claims from the
        presented JWT.

        - `type: optional "federated_identity_actor"`

          default: federated_identity_actor

        - `issuer: string`

        - `subject: string`

        - `audience: optional array of string`

        - `ip_address: optional string or null`

        - `user_agent: optional string or null`

      - `FederatedActor object`

        An external identity asserted by a trusted provider — a cloud-provider
        gateway or a customer-registered federation issuer — acting without an
        Anthropic-provisioned account or service account.

        - `type: optional "federated_actor"`

          default: federated_actor

        - `provider: Aws or Azure or Gcp or Oidc`

          - `Aws object`

            Asserting party: the AWS account the organization is bound to.

            - `type: optional "aws"`

              default: aws

            - `account_id: string`

            - `signed_principal: string`

              The AWS-signed ARN of the IAM principal that requested the token.

          - `Azure object`

            Asserting party: the Azure subscription the organization is bound to.

            - `type: optional "azure"`

              default: azure

            - `subscription_id: string`

          - `Gcp object`

            Asserting party: the GCP project the organization is bound to.

            - `type: optional "gcp"`

              default: gcp

            - `project_number: string`

          - `Oidc object`

            Asserting party: a customer-registered OIDC federation issuer.

            - `type: optional "oidc"`

              default: oidc

            - `issuer: optional string or null`

              The federation issuer's URL. Null when the presented credential failed verification.

        - `ip_address: optional string or null`

        - `subject: optional string or null`

          The provider's verified identifier for the caller; its form depends on the provider.

        - `user_agent: optional string or null`

      - `AttestedDeviceActor object`

        An attested mobile device authenticated via Apple App Attest.

        - `type: optional "attested_device_actor"`

          default: attested_device_actor

        - `external_client_id: string`

        - `kid_hash: string`

        - `ip_address: optional string or null`

        - `user_agent: optional string or null`

    - `lti_platform_id: string`

      UUID of the LTI platform

    - `lti_platform_issuer: string`

      Platform issuer URL

    - `id: optional string`

      Unique identifier for the activity e.g. 'activity_abcd1234'

    - `created_at: optional string`

      When this activity occurred.

      format: date-time

    - `organization_id: optional string or null`

      Organization ID this activity is associated with

    - `organization_uuid: optional string or null`

      Organization UUID where the activity occurred. Null when the activity is not tied to an organization (for example, login and logout events or calls to the Compliance API).

  - `LtiPlatformUpdated object`

    Anthropic staff updated an LTI platform integration on behalf of an org.

    - `type: optional "lti_platform_updated"`

      default: lti_platform_updated

    - `actor: APIActor or UserActor or UnauthenticatedUserActor or 9 more`

      - `APIActor object`

        - `type: optional "api_actor"`

          default: api_actor

        - `api_key_id: string`

        - `ip_address: string`

        - `user_agent: string`

      - `UserActor object`

        - `type: optional "user_actor"`

          default: user_actor

        - `email_address: string`

          format: email

        - `ip_address: string`

        - `user_agent: string`

        - `user_id: string`

      - `UnauthenticatedUserActor object`

        - `type: optional "unauthenticated_user_actor"`

          default: unauthenticated_user_actor

        - `ip_address: string`

        - `user_agent: string`

        - `unauthenticated_email_address: optional string or null`

          format: email

      - `AnthropicActor object`

        - `type: optional "anthropic_actor"`

          default: anthropic_actor

        - `email_address: optional string or null`

          format: email

      - `SystemActor object`

        Automated background processing performed by Anthropic systems, acting
        without a user or customer credential.

        - `type: optional "system_actor"`

          default: system_actor

        - `service: optional string or null`

          Name of the automated process that performed the action, when known.

      - `AgentActor object`

        An agent acting under its own identity rather than a user's.

        - `type: optional "agent_actor"`

          default: agent_actor

        - `agent_id: string`

          The agent's ID, such as "cagt_01HX...".

      - `AdminAPIKeyActor object`

        - `type: optional "admin_api_key_actor"`

          default: admin_api_key_actor

        - `admin_api_key_id: string`

        - `ip_address: string`

        - `user_agent: string`

      - `ServiceAccountActor object`

        - `type: optional "service_account_actor"`

          default: service_account_actor

        - `ip_address: string`

        - `service_account_id: string`

        - `user_agent: string`

      - `ScimDirectorySyncActor object`

        - `type: optional "scim_directory_sync_actor"`

          default: scim_directory_sync_actor

        - `directory_id: string`

        - `workos_event_id: string`

        - `idp_connection_type: optional string or null`

      - `FederatedIdentityActor object`

        A federated external workload authenticated via a verified OIDC token.

        Carries the verified issuer, subject, and audience claims from the
        presented JWT.

        - `type: optional "federated_identity_actor"`

          default: federated_identity_actor

        - `issuer: string`

        - `subject: string`

        - `audience: optional array of string`

        - `ip_address: optional string or null`

        - `user_agent: optional string or null`

      - `FederatedActor object`

        An external identity asserted by a trusted provider — a cloud-provider
        gateway or a customer-registered federation issuer — acting without an
        Anthropic-provisioned account or service account.

        - `type: optional "federated_actor"`

          default: federated_actor

        - `provider: Aws or Azure or Gcp or Oidc`

          - `Aws object`

            Asserting party: the AWS account the organization is bound to.

            - `type: optional "aws"`

              default: aws

            - `account_id: string`

            - `signed_principal: string`

              The AWS-signed ARN of the IAM principal that requested the token.

          - `Azure object`

            Asserting party: the Azure subscription the organization is bound to.

            - `type: optional "azure"`

              default: azure

            - `subscription_id: string`

          - `Gcp object`

            Asserting party: the GCP project the organization is bound to.

            - `type: optional "gcp"`

              default: gcp

            - `project_number: string`

          - `Oidc object`

            Asserting party: a customer-registered OIDC federation issuer.

            - `type: optional "oidc"`

              default: oidc

            - `issuer: optional string or null`

              The federation issuer's URL. Null when the presented credential failed verification.

        - `ip_address: optional string or null`

        - `subject: optional string or null`

          The provider's verified identifier for the caller; its form depends on the provider.

        - `user_agent: optional string or null`

      - `AttestedDeviceActor object`

        An attested mobile device authenticated via Apple App Attest.

        - `type: optional "attested_device_actor"`

          default: attested_device_actor

        - `external_client_id: string`

        - `kid_hash: string`

        - `ip_address: optional string or null`

        - `user_agent: optional string or null`

    - `lti_platform_id: string`

      UUID of the LTI platform

    - `id: optional string`

      Unique identifier for the activity e.g. 'activity_abcd1234'

    - `created_at: optional string`

      When this activity occurred.

      format: date-time

    - `lti_platform_issuer: optional string or null`

      Platform issuer URL

    - `organization_id: optional string or null`

      Organization ID this activity is associated with

    - `organization_uuid: optional string or null`

      Organization UUID where the activity occurred. Null when the activity is not tied to an organization (for example, login and logout events or calls to the Compliance API).

  - `MagicLinkLoginFailed object`

    A magic link sign-in attempt failed.

    - `type: optional "magic_link_login_failed"`

      default: magic_link_login_failed

    - `actor: APIActor or UserActor or UnauthenticatedUserActor or 9 more`

      - `APIActor object`

        - `type: optional "api_actor"`

          default: api_actor

        - `api_key_id: string`

        - `ip_address: string`

        - `user_agent: string`

      - `UserActor object`

        - `type: optional "user_actor"`

          default: user_actor

        - `email_address: string`

          format: email

        - `ip_address: string`

        - `user_agent: string`

        - `user_id: string`

      - `UnauthenticatedUserActor object`

        - `type: optional "unauthenticated_user_actor"`

          default: unauthenticated_user_actor

        - `ip_address: string`

        - `user_agent: string`

        - `unauthenticated_email_address: optional string or null`

          format: email

      - `AnthropicActor object`

        - `type: optional "anthropic_actor"`

          default: anthropic_actor

        - `email_address: optional string or null`

          format: email

      - `SystemActor object`

        Automated background processing performed by Anthropic systems, acting
        without a user or customer credential.

        - `type: optional "system_actor"`

          default: system_actor

        - `service: optional string or null`

          Name of the automated process that performed the action, when known.

      - `AgentActor object`

        An agent acting under its own identity rather than a user's.

        - `type: optional "agent_actor"`

          default: agent_actor

        - `agent_id: string`

          The agent's ID, such as "cagt_01HX...".

      - `AdminAPIKeyActor object`

        - `type: optional "admin_api_key_actor"`

          default: admin_api_key_actor

        - `admin_api_key_id: string`

        - `ip_address: string`

        - `user_agent: string`

      - `ServiceAccountActor object`

        - `type: optional "service_account_actor"`

          default: service_account_actor

        - `ip_address: string`

        - `service_account_id: string`

        - `user_agent: string`

      - `ScimDirectorySyncActor object`

        - `type: optional "scim_directory_sync_actor"`

          default: scim_directory_sync_actor

        - `directory_id: string`

        - `workos_event_id: string`

        - `idp_connection_type: optional string or null`

      - `FederatedIdentityActor object`

        A federated external workload authenticated via a verified OIDC token.

        Carries the verified issuer, subject, and audience claims from the
        presented JWT.

        - `type: optional "federated_identity_actor"`

          default: federated_identity_actor

        - `issuer: string`

        - `subject: string`

        - `audience: optional array of string`

        - `ip_address: optional string or null`

        - `user_agent: optional string or null`

      - `FederatedActor object`

        An external identity asserted by a trusted provider — a cloud-provider
        gateway or a customer-registered federation issuer — acting without an
        Anthropic-provisioned account or service account.

        - `type: optional "federated_actor"`

          default: federated_actor

        - `provider: Aws or Azure or Gcp or Oidc`

          - `Aws object`

            Asserting party: the AWS account the organization is bound to.

            - `type: optional "aws"`

              default: aws

            - `account_id: string`

            - `signed_principal: string`

              The AWS-signed ARN of the IAM principal that requested the token.

          - `Azure object`

            Asserting party: the Azure subscription the organization is bound to.

            - `type: optional "azure"`

              default: azure

            - `subscription_id: string`

          - `Gcp object`

            Asserting party: the GCP project the organization is bound to.

            - `type: optional "gcp"`

              default: gcp

            - `project_number: string`

          - `Oidc object`

            Asserting party: a customer-registered OIDC federation issuer.

            - `type: optional "oidc"`

              default: oidc

            - `issuer: optional string or null`

              The federation issuer's URL. Null when the presented credential failed verification.

        - `ip_address: optional string or null`

        - `subject: optional string or null`

          The provider's verified identifier for the caller; its form depends on the provider.

        - `user_agent: optional string or null`

      - `AttestedDeviceActor object`

        An attested mobile device authenticated via Apple App Attest.

        - `type: optional "attested_device_actor"`

          default: attested_device_actor

        - `external_client_id: string`

        - `kid_hash: string`

        - `ip_address: optional string or null`

        - `user_agent: optional string or null`

    - `id: optional string`

      Unique identifier for the activity e.g. 'activity_abcd1234'

    - `created_at: optional string`

      When this activity occurred.

      format: date-time

    - `organization_id: optional string or null`

      Organization ID this activity is associated with

    - `organization_uuid: optional string or null`

      Organization UUID where the activity occurred. Null when the activity is not tied to an organization (for example, login and logout events or calls to the Compliance API).

  - `MagicLinkLoginInitiated object`

    A user requested a magic link sign-in email.

    - `type: optional "magic_link_login_initiated"`

      default: magic_link_login_initiated

    - `actor: APIActor or UserActor or UnauthenticatedUserActor or 9 more`

      - `APIActor object`

        - `type: optional "api_actor"`

          default: api_actor

        - `api_key_id: string`

        - `ip_address: string`

        - `user_agent: string`

      - `UserActor object`

        - `type: optional "user_actor"`

          default: user_actor

        - `email_address: string`

          format: email

        - `ip_address: string`

        - `user_agent: string`

        - `user_id: string`

      - `UnauthenticatedUserActor object`

        - `type: optional "unauthenticated_user_actor"`

          default: unauthenticated_user_actor

        - `ip_address: string`

        - `user_agent: string`

        - `unauthenticated_email_address: optional string or null`

          format: email

      - `AnthropicActor object`

        - `type: optional "anthropic_actor"`

          default: anthropic_actor

        - `email_address: optional string or null`

          format: email

      - `SystemActor object`

        Automated background processing performed by Anthropic systems, acting
        without a user or customer credential.

        - `type: optional "system_actor"`

          default: system_actor

        - `service: optional string or null`

          Name of the automated process that performed the action, when known.

      - `AgentActor object`

        An agent acting under its own identity rather than a user's.

        - `type: optional "agent_actor"`

          default: agent_actor

        - `agent_id: string`

          The agent's ID, such as "cagt_01HX...".

      - `AdminAPIKeyActor object`

        - `type: optional "admin_api_key_actor"`

          default: admin_api_key_actor

        - `admin_api_key_id: string`

        - `ip_address: string`

        - `user_agent: string`

      - `ServiceAccountActor object`

        - `type: optional "service_account_actor"`

          default: service_account_actor

        - `ip_address: string`

        - `service_account_id: string`

        - `user_agent: string`

      - `ScimDirectorySyncActor object`

        - `type: optional "scim_directory_sync_actor"`

          default: scim_directory_sync_actor

        - `directory_id: string`

        - `workos_event_id: string`

        - `idp_connection_type: optional string or null`

      - `FederatedIdentityActor object`

        A federated external workload authenticated via a verified OIDC token.

        Carries the verified issuer, subject, and audience claims from the
        presented JWT.

        - `type: optional "federated_identity_actor"`

          default: federated_identity_actor

        - `issuer: string`

        - `subject: string`

        - `audience: optional array of string`

        - `ip_address: optional string or null`

        - `user_agent: optional string or null`

      - `FederatedActor object`

        An external identity asserted by a trusted provider — a cloud-provider
        gateway or a customer-registered federation issuer — acting without an
        Anthropic-provisioned account or service account.

        - `type: optional "federated_actor"`

          default: federated_actor

        - `provider: Aws or Azure or Gcp or Oidc`

          - `Aws object`

            Asserting party: the AWS account the organization is bound to.

            - `type: optional "aws"`

              default: aws

            - `account_id: string`

            - `signed_principal: string`

              The AWS-signed ARN of the IAM principal that requested the token.

          - `Azure object`

            Asserting party: the Azure subscription the organization is bound to.

            - `type: optional "azure"`

              default: azure

            - `subscription_id: string`

          - `Gcp object`

            Asserting party: the GCP project the organization is bound to.

            - `type: optional "gcp"`

              default: gcp

            - `project_number: string`

          - `Oidc object`

            Asserting party: a customer-registered OIDC federation issuer.

            - `type: optional "oidc"`

              default: oidc

            - `issuer: optional string or null`

              The federation issuer's URL. Null when the presented credential failed verification.

        - `ip_address: optional string or null`

        - `subject: optional string or null`

          The provider's verified identifier for the caller; its form depends on the provider.

        - `user_agent: optional string or null`

      - `AttestedDeviceActor object`

        An attested mobile device authenticated via Apple App Attest.

        - `type: optional "attested_device_actor"`

          default: attested_device_actor

        - `external_client_id: string`

        - `kid_hash: string`

        - `ip_address: optional string or null`

        - `user_agent: optional string or null`

    - `id: optional string`

      Unique identifier for the activity e.g. 'activity_abcd1234'

    - `created_at: optional string`

      When this activity occurred.

      format: date-time

    - `organization_id: optional string or null`

      Organization ID this activity is associated with

    - `organization_uuid: optional string or null`

      Organization UUID where the activity occurred. Null when the activity is not tied to an organization (for example, login and logout events or calls to the Compliance API).

  - `MagicLinkLoginSucceeded object`

    A user successfully signed in with a magic link email.

    - `type: optional "magic_link_login_succeeded"`

      default: magic_link_login_succeeded

    - `actor: APIActor or UserActor or UnauthenticatedUserActor or 9 more`

      - `APIActor object`

        - `type: optional "api_actor"`

          default: api_actor

        - `api_key_id: string`

        - `ip_address: string`

        - `user_agent: string`

      - `UserActor object`

        - `type: optional "user_actor"`

          default: user_actor

        - `email_address: string`

          format: email

        - `ip_address: string`

        - `user_agent: string`

        - `user_id: string`

      - `UnauthenticatedUserActor object`

        - `type: optional "unauthenticated_user_actor"`

          default: unauthenticated_user_actor

        - `ip_address: string`

        - `user_agent: string`

        - `unauthenticated_email_address: optional string or null`

          format: email

      - `AnthropicActor object`

        - `type: optional "anthropic_actor"`

          default: anthropic_actor

        - `email_address: optional string or null`

          format: email

      - `SystemActor object`

        Automated background processing performed by Anthropic systems, acting
        without a user or customer credential.

        - `type: optional "system_actor"`

          default: system_actor

        - `service: optional string or null`

          Name of the automated process that performed the action, when known.

      - `AgentActor object`

        An agent acting under its own identity rather than a user's.

        - `type: optional "agent_actor"`

          default: agent_actor

        - `agent_id: string`

          The agent's ID, such as "cagt_01HX...".

      - `AdminAPIKeyActor object`

        - `type: optional "admin_api_key_actor"`

          default: admin_api_key_actor

        - `admin_api_key_id: string`

        - `ip_address: string`

        - `user_agent: string`

      - `ServiceAccountActor object`

        - `type: optional "service_account_actor"`

          default: service_account_actor

        - `ip_address: string`

        - `service_account_id: string`

        - `user_agent: string`

      - `ScimDirectorySyncActor object`

        - `type: optional "scim_directory_sync_actor"`

          default: scim_directory_sync_actor

        - `directory_id: string`

        - `workos_event_id: string`

        - `idp_connection_type: optional string or null`

      - `FederatedIdentityActor object`

        A federated external workload authenticated via a verified OIDC token.

        Carries the verified issuer, subject, and audience claims from the
        presented JWT.

        - `type: optional "federated_identity_actor"`

          default: federated_identity_actor

        - `issuer: string`

        - `subject: string`

        - `audience: optional array of string`

        - `ip_address: optional string or null`

        - `user_agent: optional string or null`

      - `FederatedActor object`

        An external identity asserted by a trusted provider — a cloud-provider
        gateway or a customer-registered federation issuer — acting without an
        Anthropic-provisioned account or service account.

        - `type: optional "federated_actor"`

          default: federated_actor

        - `provider: Aws or Azure or Gcp or Oidc`

          - `Aws object`

            Asserting party: the AWS account the organization is bound to.

            - `type: optional "aws"`

              default: aws

            - `account_id: string`

            - `signed_principal: string`

              The AWS-signed ARN of the IAM principal that requested the token.

          - `Azure object`

            Asserting party: the Azure subscription the organization is bound to.

            - `type: optional "azure"`

              default: azure

            - `subscription_id: string`

          - `Gcp object`

            Asserting party: the GCP project the organization is bound to.

            - `type: optional "gcp"`

              default: gcp

            - `project_number: string`

          - `Oidc object`

            Asserting party: a customer-registered OIDC federation issuer.

            - `type: optional "oidc"`

              default: oidc

            - `issuer: optional string or null`

              The federation issuer's URL. Null when the presented credential failed verification.

        - `ip_address: optional string or null`

        - `subject: optional string or null`

          The provider's verified identifier for the caller; its form depends on the provider.

        - `user_agent: optional string or null`

      - `AttestedDeviceActor object`

        An attested mobile device authenticated via Apple App Attest.

        - `type: optional "attested_device_actor"`

          default: attested_device_actor

        - `external_client_id: string`

        - `kid_hash: string`

        - `ip_address: optional string or null`

        - `user_agent: optional string or null`

    - `id: optional string`

      Unique identifier for the activity e.g. 'activity_abcd1234'

    - `auth_method: optional "magic_link" or "unspecified" or null`

      The method the user used to authenticate. May be absent on activities recorded before this field was introduced.

      - `"magic_link"`

      - `"unspecified"`

    - `created_at: optional string`

      When this activity occurred.

      format: date-time

    - `mfa_method: optional "not_used" or "unspecified" or null`

      The second authentication factor performed during this login, if any. `null` when the second-factor status is not recorded on this event — for example, when authentication was delegated to an external identity provider and any second factor is not visible to Anthropic, or when this event is one step of a multistep login whose MFA is reported on another activity. May be absent on activities recorded before this field was introduced.

      - `"not_used"`

      - `"unspecified"`

    - `organization_id: optional string or null`

      Organization ID this activity is associated with

    - `organization_uuid: optional string or null`

      Organization UUID where the activity occurred. Null when the activity is not tied to an organization (for example, login and logout events or calls to the Compliance API).

  - `ManagedOrganizationSetupCompleted object`

    Managed (AWS Marketplace) organization setup was completed.

    - `type: optional "managed_organization_setup_completed"`

      default: managed_organization_setup_completed

    - `actor: APIActor or UserActor or UnauthenticatedUserActor or 9 more`

      - `APIActor object`

        - `type: optional "api_actor"`

          default: api_actor

        - `api_key_id: string`

        - `ip_address: string`

        - `user_agent: string`

      - `UserActor object`

        - `type: optional "user_actor"`

          default: user_actor

        - `email_address: string`

          format: email

        - `ip_address: string`

        - `user_agent: string`

        - `user_id: string`

      - `UnauthenticatedUserActor object`

        - `type: optional "unauthenticated_user_actor"`

          default: unauthenticated_user_actor

        - `ip_address: string`

        - `user_agent: string`

        - `unauthenticated_email_address: optional string or null`

          format: email

      - `AnthropicActor object`

        - `type: optional "anthropic_actor"`

          default: anthropic_actor

        - `email_address: optional string or null`

          format: email

      - `SystemActor object`

        Automated background processing performed by Anthropic systems, acting
        without a user or customer credential.

        - `type: optional "system_actor"`

          default: system_actor

        - `service: optional string or null`

          Name of the automated process that performed the action, when known.

      - `AgentActor object`

        An agent acting under its own identity rather than a user's.

        - `type: optional "agent_actor"`

          default: agent_actor

        - `agent_id: string`

          The agent's ID, such as "cagt_01HX...".

      - `AdminAPIKeyActor object`

        - `type: optional "admin_api_key_actor"`

          default: admin_api_key_actor

        - `admin_api_key_id: string`

        - `ip_address: string`

        - `user_agent: string`

      - `ServiceAccountActor object`

        - `type: optional "service_account_actor"`

          default: service_account_actor

        - `ip_address: string`

        - `service_account_id: string`

        - `user_agent: string`

      - `ScimDirectorySyncActor object`

        - `type: optional "scim_directory_sync_actor"`

          default: scim_directory_sync_actor

        - `directory_id: string`

        - `workos_event_id: string`

        - `idp_connection_type: optional string or null`

      - `FederatedIdentityActor object`

        A federated external workload authenticated via a verified OIDC token.

        Carries the verified issuer, subject, and audience claims from the
        presented JWT.

        - `type: optional "federated_identity_actor"`

          default: federated_identity_actor

        - `issuer: string`

        - `subject: string`

        - `audience: optional array of string`

        - `ip_address: optional string or null`

        - `user_agent: optional string or null`

      - `FederatedActor object`

        An external identity asserted by a trusted provider — a cloud-provider
        gateway or a customer-registered federation issuer — acting without an
        Anthropic-provisioned account or service account.

        - `type: optional "federated_actor"`

          default: federated_actor

        - `provider: Aws or Azure or Gcp or Oidc`

          - `Aws object`

            Asserting party: the AWS account the organization is bound to.

            - `type: optional "aws"`

              default: aws

            - `account_id: string`

            - `signed_principal: string`

              The AWS-signed ARN of the IAM principal that requested the token.

          - `Azure object`

            Asserting party: the Azure subscription the organization is bound to.

            - `type: optional "azure"`

              default: azure

            - `subscription_id: string`

          - `Gcp object`

            Asserting party: the GCP project the organization is bound to.

            - `type: optional "gcp"`

              default: gcp

            - `project_number: string`

          - `Oidc object`

            Asserting party: a customer-registered OIDC federation issuer.

            - `type: optional "oidc"`

              default: oidc

            - `issuer: optional string or null`

              The federation issuer's URL. Null when the presented credential failed verification.

        - `ip_address: optional string or null`

        - `subject: optional string or null`

          The provider's verified identifier for the caller; its form depends on the provider.

        - `user_agent: optional string or null`

      - `AttestedDeviceActor object`

        An attested mobile device authenticated via Apple App Attest.

        - `type: optional "attested_device_actor"`

          default: attested_device_actor

        - `external_client_id: string`

        - `kid_hash: string`

        - `ip_address: optional string or null`

        - `user_agent: optional string or null`

    - `id: optional string`

      Unique identifier for the activity e.g. 'activity_abcd1234'

    - `created_at: optional string`

      When this activity occurred.

      format: date-time

    - `organization_id: optional string or null`

      Organization ID this activity is associated with

    - `organization_uuid: optional string or null`

      Organization UUID where the activity occurred. Null when the activity is not tied to an organization (for example, login and logout events or calls to the Compliance API).

  - `MarketplaceCreated object`

    Admin created an organization marketplace.

    - `type: optional "marketplace_created"`

      default: marketplace_created

    - `actor: APIActor or UserActor or UnauthenticatedUserActor or 9 more`

      - `APIActor object`

        - `type: optional "api_actor"`

          default: api_actor

        - `api_key_id: string`

        - `ip_address: string`

        - `user_agent: string`

      - `UserActor object`

        - `type: optional "user_actor"`

          default: user_actor

        - `email_address: string`

          format: email

        - `ip_address: string`

        - `user_agent: string`

        - `user_id: string`

      - `UnauthenticatedUserActor object`

        - `type: optional "unauthenticated_user_actor"`

          default: unauthenticated_user_actor

        - `ip_address: string`

        - `user_agent: string`

        - `unauthenticated_email_address: optional string or null`

          format: email

      - `AnthropicActor object`

        - `type: optional "anthropic_actor"`

          default: anthropic_actor

        - `email_address: optional string or null`

          format: email

      - `SystemActor object`

        Automated background processing performed by Anthropic systems, acting
        without a user or customer credential.

        - `type: optional "system_actor"`

          default: system_actor

        - `service: optional string or null`

          Name of the automated process that performed the action, when known.

      - `AgentActor object`

        An agent acting under its own identity rather than a user's.

        - `type: optional "agent_actor"`

          default: agent_actor

        - `agent_id: string`

          The agent's ID, such as "cagt_01HX...".

      - `AdminAPIKeyActor object`

        - `type: optional "admin_api_key_actor"`

          default: admin_api_key_actor

        - `admin_api_key_id: string`

        - `ip_address: string`

        - `user_agent: string`

      - `ServiceAccountActor object`

        - `type: optional "service_account_actor"`

          default: service_account_actor

        - `ip_address: string`

        - `service_account_id: string`

        - `user_agent: string`

      - `ScimDirectorySyncActor object`

        - `type: optional "scim_directory_sync_actor"`

          default: scim_directory_sync_actor

        - `directory_id: string`

        - `workos_event_id: string`

        - `idp_connection_type: optional string or null`

      - `FederatedIdentityActor object`

        A federated external workload authenticated via a verified OIDC token.

        Carries the verified issuer, subject, and audience claims from the
        presented JWT.

        - `type: optional "federated_identity_actor"`

          default: federated_identity_actor

        - `issuer: string`

        - `subject: string`

        - `audience: optional array of string`

        - `ip_address: optional string or null`

        - `user_agent: optional string or null`

      - `FederatedActor object`

        An external identity asserted by a trusted provider — a cloud-provider
        gateway or a customer-registered federation issuer — acting without an
        Anthropic-provisioned account or service account.

        - `type: optional "federated_actor"`

          default: federated_actor

        - `provider: Aws or Azure or Gcp or Oidc`

          - `Aws object`

            Asserting party: the AWS account the organization is bound to.

            - `type: optional "aws"`

              default: aws

            - `account_id: string`

            - `signed_principal: string`

              The AWS-signed ARN of the IAM principal that requested the token.

          - `Azure object`

            Asserting party: the Azure subscription the organization is bound to.

            - `type: optional "azure"`

              default: azure

            - `subscription_id: string`

          - `Gcp object`

            Asserting party: the GCP project the organization is bound to.

            - `type: optional "gcp"`

              default: gcp

            - `project_number: string`

          - `Oidc object`

            Asserting party: a customer-registered OIDC federation issuer.

            - `type: optional "oidc"`

              default: oidc

            - `issuer: optional string or null`

              The federation issuer's URL. Null when the presented credential failed verification.

        - `ip_address: optional string or null`

        - `subject: optional string or null`

          The provider's verified identifier for the caller; its form depends on the provider.

        - `user_agent: optional string or null`

      - `AttestedDeviceActor object`

        An attested mobile device authenticated via Apple App Attest.

        - `type: optional "attested_device_actor"`

          default: attested_device_actor

        - `external_client_id: string`

        - `kid_hash: string`

        - `ip_address: optional string or null`

        - `user_agent: optional string or null`

    - `marketplace_id: string`

      Tagged ID of the marketplace

    - `id: optional string`

      Unique identifier for the activity e.g. 'activity_abcd1234'

    - `attestations: optional array of object`

      Legal attestations given with this change, such as "safe_for_phi"; empty when the request carried none.

      - `type: string`

        Attestation type, such as "safe_for_phi" (acceptance of the HIPAA notice shown for the change).

      - `content_hash: string`

        Digest of the legal text that was accepted, identifying its version, as the actor's client reported it (not verified against a known document).

    - `created_at: optional string`

      When this activity occurred.

      format: date-time

    - `default_installation_preference: optional string or null`

      Default installation preference the marketplace was created with, applied to its plugins that have no preference of their own (required, auto_install, available or not_available); absent when none was set

    - `organization_id: optional string or null`

      Organization ID this activity is associated with

    - `organization_uuid: optional string or null`

      Organization UUID where the activity occurred. Null when the activity is not tied to an organization (for example, login and logout events or calls to the Compliance API).

  - `MarketplaceDeleted object`

    Admin deleted an organization marketplace.

    - `type: optional "marketplace_deleted"`

      default: marketplace_deleted

    - `actor: APIActor or UserActor or UnauthenticatedUserActor or 9 more`

      - `APIActor object`

        - `type: optional "api_actor"`

          default: api_actor

        - `api_key_id: string`

        - `ip_address: string`

        - `user_agent: string`

      - `UserActor object`

        - `type: optional "user_actor"`

          default: user_actor

        - `email_address: string`

          format: email

        - `ip_address: string`

        - `user_agent: string`

        - `user_id: string`

      - `UnauthenticatedUserActor object`

        - `type: optional "unauthenticated_user_actor"`

          default: unauthenticated_user_actor

        - `ip_address: string`

        - `user_agent: string`

        - `unauthenticated_email_address: optional string or null`

          format: email

      - `AnthropicActor object`

        - `type: optional "anthropic_actor"`

          default: anthropic_actor

        - `email_address: optional string or null`

          format: email

      - `SystemActor object`

        Automated background processing performed by Anthropic systems, acting
        without a user or customer credential.

        - `type: optional "system_actor"`

          default: system_actor

        - `service: optional string or null`

          Name of the automated process that performed the action, when known.

      - `AgentActor object`

        An agent acting under its own identity rather than a user's.

        - `type: optional "agent_actor"`

          default: agent_actor

        - `agent_id: string`

          The agent's ID, such as "cagt_01HX...".

      - `AdminAPIKeyActor object`

        - `type: optional "admin_api_key_actor"`

          default: admin_api_key_actor

        - `admin_api_key_id: string`

        - `ip_address: string`

        - `user_agent: string`

      - `ServiceAccountActor object`

        - `type: optional "service_account_actor"`

          default: service_account_actor

        - `ip_address: string`

        - `service_account_id: string`

        - `user_agent: string`

      - `ScimDirectorySyncActor object`

        - `type: optional "scim_directory_sync_actor"`

          default: scim_directory_sync_actor

        - `directory_id: string`

        - `workos_event_id: string`

        - `idp_connection_type: optional string or null`

      - `FederatedIdentityActor object`

        A federated external workload authenticated via a verified OIDC token.

        Carries the verified issuer, subject, and audience claims from the
        presented JWT.

        - `type: optional "federated_identity_actor"`

          default: federated_identity_actor

        - `issuer: string`

        - `subject: string`

        - `audience: optional array of string`

        - `ip_address: optional string or null`

        - `user_agent: optional string or null`

      - `FederatedActor object`

        An external identity asserted by a trusted provider — a cloud-provider
        gateway or a customer-registered federation issuer — acting without an
        Anthropic-provisioned account or service account.

        - `type: optional "federated_actor"`

          default: federated_actor

        - `provider: Aws or Azure or Gcp or Oidc`

          - `Aws object`

            Asserting party: the AWS account the organization is bound to.

            - `type: optional "aws"`

              default: aws

            - `account_id: string`

            - `signed_principal: string`

              The AWS-signed ARN of the IAM principal that requested the token.

          - `Azure object`

            Asserting party: the Azure subscription the organization is bound to.

            - `type: optional "azure"`

              default: azure

            - `subscription_id: string`

          - `Gcp object`

            Asserting party: the GCP project the organization is bound to.

            - `type: optional "gcp"`

              default: gcp

            - `project_number: string`

          - `Oidc object`

            Asserting party: a customer-registered OIDC federation issuer.

            - `type: optional "oidc"`

              default: oidc

            - `issuer: optional string or null`

              The federation issuer's URL. Null when the presented credential failed verification.

        - `ip_address: optional string or null`

        - `subject: optional string or null`

          The provider's verified identifier for the caller; its form depends on the provider.

        - `user_agent: optional string or null`

      - `AttestedDeviceActor object`

        An attested mobile device authenticated via Apple App Attest.

        - `type: optional "attested_device_actor"`

          default: attested_device_actor

        - `external_client_id: string`

        - `kid_hash: string`

        - `ip_address: optional string or null`

        - `user_agent: optional string or null`

    - `marketplace_id: string`

      Tagged ID of the marketplace

    - `id: optional string`

      Unique identifier for the activity e.g. 'activity_abcd1234'

    - `created_at: optional string`

      When this activity occurred.

      format: date-time

    - `organization_id: optional string or null`

      Organization ID this activity is associated with

    - `organization_uuid: optional string or null`

      Organization UUID where the activity occurred. Null when the activity is not tied to an organization (for example, login and logout events or calls to the Compliance API).

  - `MarketplaceManagerRoleAssigned object`

    Admin allowed an RBAC custom role to manage an organization plugin marketplace.

    - `type: optional "marketplace_manager_role_assigned"`

      default: marketplace_manager_role_assigned

    - `actor: APIActor or UserActor or UnauthenticatedUserActor or 9 more`

      - `APIActor object`

        - `type: optional "api_actor"`

          default: api_actor

        - `api_key_id: string`

        - `ip_address: string`

        - `user_agent: string`

      - `UserActor object`

        - `type: optional "user_actor"`

          default: user_actor

        - `email_address: string`

          format: email

        - `ip_address: string`

        - `user_agent: string`

        - `user_id: string`

      - `UnauthenticatedUserActor object`

        - `type: optional "unauthenticated_user_actor"`

          default: unauthenticated_user_actor

        - `ip_address: string`

        - `user_agent: string`

        - `unauthenticated_email_address: optional string or null`

          format: email

      - `AnthropicActor object`

        - `type: optional "anthropic_actor"`

          default: anthropic_actor

        - `email_address: optional string or null`

          format: email

      - `SystemActor object`

        Automated background processing performed by Anthropic systems, acting
        without a user or customer credential.

        - `type: optional "system_actor"`

          default: system_actor

        - `service: optional string or null`

          Name of the automated process that performed the action, when known.

      - `AgentActor object`

        An agent acting under its own identity rather than a user's.

        - `type: optional "agent_actor"`

          default: agent_actor

        - `agent_id: string`

          The agent's ID, such as "cagt_01HX...".

      - `AdminAPIKeyActor object`

        - `type: optional "admin_api_key_actor"`

          default: admin_api_key_actor

        - `admin_api_key_id: string`

        - `ip_address: string`

        - `user_agent: string`

      - `ServiceAccountActor object`

        - `type: optional "service_account_actor"`

          default: service_account_actor

        - `ip_address: string`

        - `service_account_id: string`

        - `user_agent: string`

      - `ScimDirectorySyncActor object`

        - `type: optional "scim_directory_sync_actor"`

          default: scim_directory_sync_actor

        - `directory_id: string`

        - `workos_event_id: string`

        - `idp_connection_type: optional string or null`

      - `FederatedIdentityActor object`

        A federated external workload authenticated via a verified OIDC token.

        Carries the verified issuer, subject, and audience claims from the
        presented JWT.

        - `type: optional "federated_identity_actor"`

          default: federated_identity_actor

        - `issuer: string`

        - `subject: string`

        - `audience: optional array of string`

        - `ip_address: optional string or null`

        - `user_agent: optional string or null`

      - `FederatedActor object`

        An external identity asserted by a trusted provider — a cloud-provider
        gateway or a customer-registered federation issuer — acting without an
        Anthropic-provisioned account or service account.

        - `type: optional "federated_actor"`

          default: federated_actor

        - `provider: Aws or Azure or Gcp or Oidc`

          - `Aws object`

            Asserting party: the AWS account the organization is bound to.

            - `type: optional "aws"`

              default: aws

            - `account_id: string`

            - `signed_principal: string`

              The AWS-signed ARN of the IAM principal that requested the token.

          - `Azure object`

            Asserting party: the Azure subscription the organization is bound to.

            - `type: optional "azure"`

              default: azure

            - `subscription_id: string`

          - `Gcp object`

            Asserting party: the GCP project the organization is bound to.

            - `type: optional "gcp"`

              default: gcp

            - `project_number: string`

          - `Oidc object`

            Asserting party: a customer-registered OIDC federation issuer.

            - `type: optional "oidc"`

              default: oidc

            - `issuer: optional string or null`

              The federation issuer's URL. Null when the presented credential failed verification.

        - `ip_address: optional string or null`

        - `subject: optional string or null`

          The provider's verified identifier for the caller; its form depends on the provider.

        - `user_agent: optional string or null`

      - `AttestedDeviceActor object`

        An attested mobile device authenticated via Apple App Attest.

        - `type: optional "attested_device_actor"`

          default: attested_device_actor

        - `external_client_id: string`

        - `kid_hash: string`

        - `ip_address: optional string or null`

        - `user_agent: optional string or null`

    - `marketplace_id: string`

      Tagged ID of the marketplace the role may now manage

    - `role_id: string`

      Tagged ID of the role

    - `id: optional string`

      Unique identifier for the activity e.g. 'activity_abcd1234'

    - `created_at: optional string`

      When this activity occurred.

      format: date-time

    - `organization_id: optional string or null`

      Organization ID this activity is associated with

    - `organization_uuid: optional string or null`

      Organization UUID where the activity occurred. Null when the activity is not tied to an organization (for example, login and logout events or calls to the Compliance API).

  - `MarketplaceManagerRoleUnassigned object`

    Admin stopped an RBAC custom role from managing an organization plugin marketplace.

    - `type: optional "marketplace_manager_role_unassigned"`

      default: marketplace_manager_role_unassigned

    - `actor: APIActor or UserActor or UnauthenticatedUserActor or 9 more`

      - `APIActor object`

        - `type: optional "api_actor"`

          default: api_actor

        - `api_key_id: string`

        - `ip_address: string`

        - `user_agent: string`

      - `UserActor object`

        - `type: optional "user_actor"`

          default: user_actor

        - `email_address: string`

          format: email

        - `ip_address: string`

        - `user_agent: string`

        - `user_id: string`

      - `UnauthenticatedUserActor object`

        - `type: optional "unauthenticated_user_actor"`

          default: unauthenticated_user_actor

        - `ip_address: string`

        - `user_agent: string`

        - `unauthenticated_email_address: optional string or null`

          format: email

      - `AnthropicActor object`

        - `type: optional "anthropic_actor"`

          default: anthropic_actor

        - `email_address: optional string or null`

          format: email

      - `SystemActor object`

        Automated background processing performed by Anthropic systems, acting
        without a user or customer credential.

        - `type: optional "system_actor"`

          default: system_actor

        - `service: optional string or null`

          Name of the automated process that performed the action, when known.

      - `AgentActor object`

        An agent acting under its own identity rather than a user's.

        - `type: optional "agent_actor"`

          default: agent_actor

        - `agent_id: string`

          The agent's ID, such as "cagt_01HX...".

      - `AdminAPIKeyActor object`

        - `type: optional "admin_api_key_actor"`

          default: admin_api_key_actor

        - `admin_api_key_id: string`

        - `ip_address: string`

        - `user_agent: string`

      - `ServiceAccountActor object`

        - `type: optional "service_account_actor"`

          default: service_account_actor

        - `ip_address: string`

        - `service_account_id: string`

        - `user_agent: string`

      - `ScimDirectorySyncActor object`

        - `type: optional "scim_directory_sync_actor"`

          default: scim_directory_sync_actor

        - `directory_id: string`

        - `workos_event_id: string`

        - `idp_connection_type: optional string or null`

      - `FederatedIdentityActor object`

        A federated external workload authenticated via a verified OIDC token.

        Carries the verified issuer, subject, and audience claims from the
        presented JWT.

        - `type: optional "federated_identity_actor"`

          default: federated_identity_actor

        - `issuer: string`

        - `subject: string`

        - `audience: optional array of string`

        - `ip_address: optional string or null`

        - `user_agent: optional string or null`

      - `FederatedActor object`

        An external identity asserted by a trusted provider — a cloud-provider
        gateway or a customer-registered federation issuer — acting without an
        Anthropic-provisioned account or service account.

        - `type: optional "federated_actor"`

          default: federated_actor

        - `provider: Aws or Azure or Gcp or Oidc`

          - `Aws object`

            Asserting party: the AWS account the organization is bound to.

            - `type: optional "aws"`

              default: aws

            - `account_id: string`

            - `signed_principal: string`

              The AWS-signed ARN of the IAM principal that requested the token.

          - `Azure object`

            Asserting party: the Azure subscription the organization is bound to.

            - `type: optional "azure"`

              default: azure

            - `subscription_id: string`

          - `Gcp object`

            Asserting party: the GCP project the organization is bound to.

            - `type: optional "gcp"`

              default: gcp

            - `project_number: string`

          - `Oidc object`

            Asserting party: a customer-registered OIDC federation issuer.

            - `type: optional "oidc"`

              default: oidc

            - `issuer: optional string or null`

              The federation issuer's URL. Null when the presented credential failed verification.

        - `ip_address: optional string or null`

        - `subject: optional string or null`

          The provider's verified identifier for the caller; its form depends on the provider.

        - `user_agent: optional string or null`

      - `AttestedDeviceActor object`

        An attested mobile device authenticated via Apple App Attest.

        - `type: optional "attested_device_actor"`

          default: attested_device_actor

        - `external_client_id: string`

        - `kid_hash: string`

        - `ip_address: optional string or null`

        - `user_agent: optional string or null`

    - `marketplace_id: string`

      Tagged ID of the marketplace the role no longer manages

    - `role_id: string`

      Tagged ID of the role

    - `id: optional string`

      Unique identifier for the activity e.g. 'activity_abcd1234'

    - `created_at: optional string`

      When this activity occurred.

      format: date-time

    - `organization_id: optional string or null`

      Organization ID this activity is associated with

    - `organization_uuid: optional string or null`

      Organization UUID where the activity occurred. Null when the activity is not tied to an organization (for example, login and logout events or calls to the Compliance API).

  - `MarketplaceUpdated object`

    Admin updated an organization marketplace.

    - `type: optional "marketplace_updated"`

      default: marketplace_updated

    - `actor: APIActor or UserActor or UnauthenticatedUserActor or 9 more`

      - `APIActor object`

        - `type: optional "api_actor"`

          default: api_actor

        - `api_key_id: string`

        - `ip_address: string`

        - `user_agent: string`

      - `UserActor object`

        - `type: optional "user_actor"`

          default: user_actor

        - `email_address: string`

          format: email

        - `ip_address: string`

        - `user_agent: string`

        - `user_id: string`

      - `UnauthenticatedUserActor object`

        - `type: optional "unauthenticated_user_actor"`

          default: unauthenticated_user_actor

        - `ip_address: string`

        - `user_agent: string`

        - `unauthenticated_email_address: optional string or null`

          format: email

      - `AnthropicActor object`

        - `type: optional "anthropic_actor"`

          default: anthropic_actor

        - `email_address: optional string or null`

          format: email

      - `SystemActor object`

        Automated background processing performed by Anthropic systems, acting
        without a user or customer credential.

        - `type: optional "system_actor"`

          default: system_actor

        - `service: optional string or null`

          Name of the automated process that performed the action, when known.

      - `AgentActor object`

        An agent acting under its own identity rather than a user's.

        - `type: optional "agent_actor"`

          default: agent_actor

        - `agent_id: string`

          The agent's ID, such as "cagt_01HX...".

      - `AdminAPIKeyActor object`

        - `type: optional "admin_api_key_actor"`

          default: admin_api_key_actor

        - `admin_api_key_id: string`

        - `ip_address: string`

        - `user_agent: string`

      - `ServiceAccountActor object`

        - `type: optional "service_account_actor"`

          default: service_account_actor

        - `ip_address: string`

        - `service_account_id: string`

        - `user_agent: string`

      - `ScimDirectorySyncActor object`

        - `type: optional "scim_directory_sync_actor"`

          default: scim_directory_sync_actor

        - `directory_id: string`

        - `workos_event_id: string`

        - `idp_connection_type: optional string or null`

      - `FederatedIdentityActor object`

        A federated external workload authenticated via a verified OIDC token.

        Carries the verified issuer, subject, and audience claims from the
        presented JWT.

        - `type: optional "federated_identity_actor"`

          default: federated_identity_actor

        - `issuer: string`

        - `subject: string`

        - `audience: optional array of string`

        - `ip_address: optional string or null`

        - `user_agent: optional string or null`

      - `FederatedActor object`

        An external identity asserted by a trusted provider — a cloud-provider
        gateway or a customer-registered federation issuer — acting without an
        Anthropic-provisioned account or service account.

        - `type: optional "federated_actor"`

          default: federated_actor

        - `provider: Aws or Azure or Gcp or Oidc`

          - `Aws object`

            Asserting party: the AWS account the organization is bound to.

            - `type: optional "aws"`

              default: aws

            - `account_id: string`

            - `signed_principal: string`

              The AWS-signed ARN of the IAM principal that requested the token.

          - `Azure object`

            Asserting party: the Azure subscription the organization is bound to.

            - `type: optional "azure"`

              default: azure

            - `subscription_id: string`

          - `Gcp object`

            Asserting party: the GCP project the organization is bound to.

            - `type: optional "gcp"`

              default: gcp

            - `project_number: string`

          - `Oidc object`

            Asserting party: a customer-registered OIDC federation issuer.

            - `type: optional "oidc"`

              default: oidc

            - `issuer: optional string or null`

              The federation issuer's URL. Null when the presented credential failed verification.

        - `ip_address: optional string or null`

        - `subject: optional string or null`

          The provider's verified identifier for the caller; its form depends on the provider.

        - `user_agent: optional string or null`

      - `AttestedDeviceActor object`

        An attested mobile device authenticated via Apple App Attest.

        - `type: optional "attested_device_actor"`

          default: attested_device_actor

        - `external_client_id: string`

        - `kid_hash: string`

        - `ip_address: optional string or null`

        - `user_agent: optional string or null`

    - `marketplace_id: string`

      Tagged ID of the marketplace

    - `id: optional string`

      Unique identifier for the activity e.g. 'activity_abcd1234'

    - `attestations: optional array of object`

      Legal attestations given with this change, such as "safe_for_phi"; empty when the request carried none.

      - `type: string`

        Attestation type, such as "safe_for_phi" (acceptance of the HIPAA notice shown for the change).

      - `content_hash: string`

        Digest of the legal text that was accepted, identifying its version, as the actor's client reported it (not verified against a known document).

    - `created_at: optional string`

      When this activity occurred.

      format: date-time

    - `organization_id: optional string or null`

      Organization ID this activity is associated with

    - `organization_uuid: optional string or null`

      Organization UUID where the activity occurred. Null when the activity is not tied to an organization (for example, login and logout events or calls to the Compliance API).

    - `updates: optional array of object`

      The setting changes applied in this update; empty for an update that changed no recorded setting (such as a sync)

      - `type: "default_installation_preference" or "unspecified"`

        The marketplace setting that changed

        - `"default_installation_preference"`

        - `"unspecified"`

      - `current_value: string`

        Setting value immediately after this change; empty when the setting is no longer set

      - `previous_value: string`

        Setting value immediately before this change; empty when the setting was not set

  - `MarketplaceWebhookDeleted object`

    Admin removed the GitHub push webhook for a marketplace.

    - `type: optional "marketplace_webhook_deleted"`

      default: marketplace_webhook_deleted

    - `actor: APIActor or UserActor or UnauthenticatedUserActor or 9 more`

      - `APIActor object`

        - `type: optional "api_actor"`

          default: api_actor

        - `api_key_id: string`

        - `ip_address: string`

        - `user_agent: string`

      - `UserActor object`

        - `type: optional "user_actor"`

          default: user_actor

        - `email_address: string`

          format: email

        - `ip_address: string`

        - `user_agent: string`

        - `user_id: string`

      - `UnauthenticatedUserActor object`

        - `type: optional "unauthenticated_user_actor"`

          default: unauthenticated_user_actor

        - `ip_address: string`

        - `user_agent: string`

        - `unauthenticated_email_address: optional string or null`

          format: email

      - `AnthropicActor object`

        - `type: optional "anthropic_actor"`

          default: anthropic_actor

        - `email_address: optional string or null`

          format: email

      - `SystemActor object`

        Automated background processing performed by Anthropic systems, acting
        without a user or customer credential.

        - `type: optional "system_actor"`

          default: system_actor

        - `service: optional string or null`

          Name of the automated process that performed the action, when known.

      - `AgentActor object`

        An agent acting under its own identity rather than a user's.

        - `type: optional "agent_actor"`

          default: agent_actor

        - `agent_id: string`

          The agent's ID, such as "cagt_01HX...".

      - `AdminAPIKeyActor object`

        - `type: optional "admin_api_key_actor"`

          default: admin_api_key_actor

        - `admin_api_key_id: string`

        - `ip_address: string`

        - `user_agent: string`

      - `ServiceAccountActor object`

        - `type: optional "service_account_actor"`

          default: service_account_actor

        - `ip_address: string`

        - `service_account_id: string`

        - `user_agent: string`

      - `ScimDirectorySyncActor object`

        - `type: optional "scim_directory_sync_actor"`

          default: scim_directory_sync_actor

        - `directory_id: string`

        - `workos_event_id: string`

        - `idp_connection_type: optional string or null`

      - `FederatedIdentityActor object`

        A federated external workload authenticated via a verified OIDC token.

        Carries the verified issuer, subject, and audience claims from the
        presented JWT.

        - `type: optional "federated_identity_actor"`

          default: federated_identity_actor

        - `issuer: string`

        - `subject: string`

        - `audience: optional array of string`

        - `ip_address: optional string or null`

        - `user_agent: optional string or null`

      - `FederatedActor object`

        An external identity asserted by a trusted provider — a cloud-provider
        gateway or a customer-registered federation issuer — acting without an
        Anthropic-provisioned account or service account.

        - `type: optional "federated_actor"`

          default: federated_actor

        - `provider: Aws or Azure or Gcp or Oidc`

          - `Aws object`

            Asserting party: the AWS account the organization is bound to.

            - `type: optional "aws"`

              default: aws

            - `account_id: string`

            - `signed_principal: string`

              The AWS-signed ARN of the IAM principal that requested the token.

          - `Azure object`

            Asserting party: the Azure subscription the organization is bound to.

            - `type: optional "azure"`

              default: azure

            - `subscription_id: string`

          - `Gcp object`

            Asserting party: the GCP project the organization is bound to.

            - `type: optional "gcp"`

              default: gcp

            - `project_number: string`

          - `Oidc object`

            Asserting party: a customer-registered OIDC federation issuer.

            - `type: optional "oidc"`

              default: oidc

            - `issuer: optional string or null`

              The federation issuer's URL. Null when the presented credential failed verification.

        - `ip_address: optional string or null`

        - `subject: optional string or null`

          The provider's verified identifier for the caller; its form depends on the provider.

        - `user_agent: optional string or null`

      - `AttestedDeviceActor object`

        An attested mobile device authenticated via Apple App Attest.

        - `type: optional "attested_device_actor"`

          default: attested_device_actor

        - `external_client_id: string`

        - `kid_hash: string`

        - `ip_address: optional string or null`

        - `user_agent: optional string or null`

    - `marketplace_id: string`

      Tagged ID of the marketplace

    - `id: optional string`

      Unique identifier for the activity e.g. 'activity_abcd1234'

    - `created_at: optional string`

      When this activity occurred.

      format: date-time

    - `organization_id: optional string or null`

      Organization ID this activity is associated with

    - `organization_uuid: optional string or null`

      Organization UUID where the activity occurred. Null when the activity is not tied to an organization (for example, login and logout events or calls to the Compliance API).

  - `MarketplaceWebhookProvisioned object`

    Admin provisioned a GitHub push webhook for a marketplace.

    - `type: optional "marketplace_webhook_provisioned"`

      default: marketplace_webhook_provisioned

    - `actor: APIActor or UserActor or UnauthenticatedUserActor or 9 more`

      - `APIActor object`

        - `type: optional "api_actor"`

          default: api_actor

        - `api_key_id: string`

        - `ip_address: string`

        - `user_agent: string`

      - `UserActor object`

        - `type: optional "user_actor"`

          default: user_actor

        - `email_address: string`

          format: email

        - `ip_address: string`

        - `user_agent: string`

        - `user_id: string`

      - `UnauthenticatedUserActor object`

        - `type: optional "unauthenticated_user_actor"`

          default: unauthenticated_user_actor

        - `ip_address: string`

        - `user_agent: string`

        - `unauthenticated_email_address: optional string or null`

          format: email

      - `AnthropicActor object`

        - `type: optional "anthropic_actor"`

          default: anthropic_actor

        - `email_address: optional string or null`

          format: email

      - `SystemActor object`

        Automated background processing performed by Anthropic systems, acting
        without a user or customer credential.

        - `type: optional "system_actor"`

          default: system_actor

        - `service: optional string or null`

          Name of the automated process that performed the action, when known.

      - `AgentActor object`

        An agent acting under its own identity rather than a user's.

        - `type: optional "agent_actor"`

          default: agent_actor

        - `agent_id: string`

          The agent's ID, such as "cagt_01HX...".

      - `AdminAPIKeyActor object`

        - `type: optional "admin_api_key_actor"`

          default: admin_api_key_actor

        - `admin_api_key_id: string`

        - `ip_address: string`

        - `user_agent: string`

      - `ServiceAccountActor object`

        - `type: optional "service_account_actor"`

          default: service_account_actor

        - `ip_address: string`

        - `service_account_id: string`

        - `user_agent: string`

      - `ScimDirectorySyncActor object`

        - `type: optional "scim_directory_sync_actor"`

          default: scim_directory_sync_actor

        - `directory_id: string`

        - `workos_event_id: string`

        - `idp_connection_type: optional string or null`

      - `FederatedIdentityActor object`

        A federated external workload authenticated via a verified OIDC token.

        Carries the verified issuer, subject, and audience claims from the
        presented JWT.

        - `type: optional "federated_identity_actor"`

          default: federated_identity_actor

        - `issuer: string`

        - `subject: string`

        - `audience: optional array of string`

        - `ip_address: optional string or null`

        - `user_agent: optional string or null`

      - `FederatedActor object`

        An external identity asserted by a trusted provider — a cloud-provider
        gateway or a customer-registered federation issuer — acting without an
        Anthropic-provisioned account or service account.

        - `type: optional "federated_actor"`

          default: federated_actor

        - `provider: Aws or Azure or Gcp or Oidc`

          - `Aws object`

            Asserting party: the AWS account the organization is bound to.

            - `type: optional "aws"`

              default: aws

            - `account_id: string`

            - `signed_principal: string`

              The AWS-signed ARN of the IAM principal that requested the token.

          - `Azure object`

            Asserting party: the Azure subscription the organization is bound to.

            - `type: optional "azure"`

              default: azure

            - `subscription_id: string`

          - `Gcp object`

            Asserting party: the GCP project the organization is bound to.

            - `type: optional "gcp"`

              default: gcp

            - `project_number: string`

          - `Oidc object`

            Asserting party: a customer-registered OIDC federation issuer.

            - `type: optional "oidc"`

              default: oidc

            - `issuer: optional string or null`

              The federation issuer's URL. Null when the presented credential failed verification.

        - `ip_address: optional string or null`

        - `subject: optional string or null`

          The provider's verified identifier for the caller; its form depends on the provider.

        - `user_agent: optional string or null`

      - `AttestedDeviceActor object`

        An attested mobile device authenticated via Apple App Attest.

        - `type: optional "attested_device_actor"`

          default: attested_device_actor

        - `external_client_id: string`

        - `kid_hash: string`

        - `ip_address: optional string or null`

        - `user_agent: optional string or null`

    - `marketplace_id: string`

      Tagged ID of the marketplace

    - `id: optional string`

      Unique identifier for the activity e.g. 'activity_abcd1234'

    - `created_at: optional string`

      When this activity occurred.

      format: date-time

    - `github_webhook_id: optional number or null`

      GitHub-assigned webhook ID returned by the hooks API

    - `organization_id: optional string or null`

      Organization ID this activity is associated with

    - `organization_uuid: optional string or null`

      Organization UUID where the activity occurred. Null when the activity is not tied to an organization (for example, login and logout events or calls to the Compliance API).

  - `McpDirectoryServerCreated object`

    The organization created a draft MCP directory listing.

    - `type: optional "mcp_directory_server_created"`

      default: mcp_directory_server_created

    - `actor: APIActor or UserActor or UnauthenticatedUserActor or 9 more`

      - `APIActor object`

        - `type: optional "api_actor"`

          default: api_actor

        - `api_key_id: string`

        - `ip_address: string`

        - `user_agent: string`

      - `UserActor object`

        - `type: optional "user_actor"`

          default: user_actor

        - `email_address: string`

          format: email

        - `ip_address: string`

        - `user_agent: string`

        - `user_id: string`

      - `UnauthenticatedUserActor object`

        - `type: optional "unauthenticated_user_actor"`

          default: unauthenticated_user_actor

        - `ip_address: string`

        - `user_agent: string`

        - `unauthenticated_email_address: optional string or null`

          format: email

      - `AnthropicActor object`

        - `type: optional "anthropic_actor"`

          default: anthropic_actor

        - `email_address: optional string or null`

          format: email

      - `SystemActor object`

        Automated background processing performed by Anthropic systems, acting
        without a user or customer credential.

        - `type: optional "system_actor"`

          default: system_actor

        - `service: optional string or null`

          Name of the automated process that performed the action, when known.

      - `AgentActor object`

        An agent acting under its own identity rather than a user's.

        - `type: optional "agent_actor"`

          default: agent_actor

        - `agent_id: string`

          The agent's ID, such as "cagt_01HX...".

      - `AdminAPIKeyActor object`

        - `type: optional "admin_api_key_actor"`

          default: admin_api_key_actor

        - `admin_api_key_id: string`

        - `ip_address: string`

        - `user_agent: string`

      - `ServiceAccountActor object`

        - `type: optional "service_account_actor"`

          default: service_account_actor

        - `ip_address: string`

        - `service_account_id: string`

        - `user_agent: string`

      - `ScimDirectorySyncActor object`

        - `type: optional "scim_directory_sync_actor"`

          default: scim_directory_sync_actor

        - `directory_id: string`

        - `workos_event_id: string`

        - `idp_connection_type: optional string or null`

      - `FederatedIdentityActor object`

        A federated external workload authenticated via a verified OIDC token.

        Carries the verified issuer, subject, and audience claims from the
        presented JWT.

        - `type: optional "federated_identity_actor"`

          default: federated_identity_actor

        - `issuer: string`

        - `subject: string`

        - `audience: optional array of string`

        - `ip_address: optional string or null`

        - `user_agent: optional string or null`

      - `FederatedActor object`

        An external identity asserted by a trusted provider — a cloud-provider
        gateway or a customer-registered federation issuer — acting without an
        Anthropic-provisioned account or service account.

        - `type: optional "federated_actor"`

          default: federated_actor

        - `provider: Aws or Azure or Gcp or Oidc`

          - `Aws object`

            Asserting party: the AWS account the organization is bound to.

            - `type: optional "aws"`

              default: aws

            - `account_id: string`

            - `signed_principal: string`

              The AWS-signed ARN of the IAM principal that requested the token.

          - `Azure object`

            Asserting party: the Azure subscription the organization is bound to.

            - `type: optional "azure"`

              default: azure

            - `subscription_id: string`

          - `Gcp object`

            Asserting party: the GCP project the organization is bound to.

            - `type: optional "gcp"`

              default: gcp

            - `project_number: string`

          - `Oidc object`

            Asserting party: a customer-registered OIDC federation issuer.

            - `type: optional "oidc"`

              default: oidc

            - `issuer: optional string or null`

              The federation issuer's URL. Null when the presented credential failed verification.

        - `ip_address: optional string or null`

        - `subject: optional string or null`

          The provider's verified identifier for the caller; its form depends on the provider.

        - `user_agent: optional string or null`

      - `AttestedDeviceActor object`

        An attested mobile device authenticated via Apple App Attest.

        - `type: optional "attested_device_actor"`

          default: attested_device_actor

        - `external_client_id: string`

        - `kid_hash: string`

        - `ip_address: optional string or null`

        - `user_agent: optional string or null`

    - `mcp_directory_server_id: string`

      Tagged ID of the MCP directory listing

    - `id: optional string`

      Unique identifier for the activity e.g. 'activity_abcd1234'

    - `created_at: optional string`

      When this activity occurred.

      format: date-time

    - `organization_id: optional string or null`

      Organization ID this activity is associated with

    - `organization_uuid: optional string or null`

      Organization UUID where the activity occurred. Null when the activity is not tied to an organization (for example, login and logout events or calls to the Compliance API).

  - `McpDirectoryServerDeleted object`

    The organization deleted its MCP directory listing.

    - `type: optional "mcp_directory_server_deleted"`

      default: mcp_directory_server_deleted

    - `actor: APIActor or UserActor or UnauthenticatedUserActor or 9 more`

      - `APIActor object`

        - `type: optional "api_actor"`

          default: api_actor

        - `api_key_id: string`

        - `ip_address: string`

        - `user_agent: string`

      - `UserActor object`

        - `type: optional "user_actor"`

          default: user_actor

        - `email_address: string`

          format: email

        - `ip_address: string`

        - `user_agent: string`

        - `user_id: string`

      - `UnauthenticatedUserActor object`

        - `type: optional "unauthenticated_user_actor"`

          default: unauthenticated_user_actor

        - `ip_address: string`

        - `user_agent: string`

        - `unauthenticated_email_address: optional string or null`

          format: email

      - `AnthropicActor object`

        - `type: optional "anthropic_actor"`

          default: anthropic_actor

        - `email_address: optional string or null`

          format: email

      - `SystemActor object`

        Automated background processing performed by Anthropic systems, acting
        without a user or customer credential.

        - `type: optional "system_actor"`

          default: system_actor

        - `service: optional string or null`

          Name of the automated process that performed the action, when known.

      - `AgentActor object`

        An agent acting under its own identity rather than a user's.

        - `type: optional "agent_actor"`

          default: agent_actor

        - `agent_id: string`

          The agent's ID, such as "cagt_01HX...".

      - `AdminAPIKeyActor object`

        - `type: optional "admin_api_key_actor"`

          default: admin_api_key_actor

        - `admin_api_key_id: string`

        - `ip_address: string`

        - `user_agent: string`

      - `ServiceAccountActor object`

        - `type: optional "service_account_actor"`

          default: service_account_actor

        - `ip_address: string`

        - `service_account_id: string`

        - `user_agent: string`

      - `ScimDirectorySyncActor object`

        - `type: optional "scim_directory_sync_actor"`

          default: scim_directory_sync_actor

        - `directory_id: string`

        - `workos_event_id: string`

        - `idp_connection_type: optional string or null`

      - `FederatedIdentityActor object`

        A federated external workload authenticated via a verified OIDC token.

        Carries the verified issuer, subject, and audience claims from the
        presented JWT.

        - `type: optional "federated_identity_actor"`

          default: federated_identity_actor

        - `issuer: string`

        - `subject: string`

        - `audience: optional array of string`

        - `ip_address: optional string or null`

        - `user_agent: optional string or null`

      - `FederatedActor object`

        An external identity asserted by a trusted provider — a cloud-provider
        gateway or a customer-registered federation issuer — acting without an
        Anthropic-provisioned account or service account.

        - `type: optional "federated_actor"`

          default: federated_actor

        - `provider: Aws or Azure or Gcp or Oidc`

          - `Aws object`

            Asserting party: the AWS account the organization is bound to.

            - `type: optional "aws"`

              default: aws

            - `account_id: string`

            - `signed_principal: string`

              The AWS-signed ARN of the IAM principal that requested the token.

          - `Azure object`

            Asserting party: the Azure subscription the organization is bound to.

            - `type: optional "azure"`

              default: azure

            - `subscription_id: string`

          - `Gcp object`

            Asserting party: the GCP project the organization is bound to.

            - `type: optional "gcp"`

              default: gcp

            - `project_number: string`

          - `Oidc object`

            Asserting party: a customer-registered OIDC federation issuer.

            - `type: optional "oidc"`

              default: oidc

            - `issuer: optional string or null`

              The federation issuer's URL. Null when the presented credential failed verification.

        - `ip_address: optional string or null`

        - `subject: optional string or null`

          The provider's verified identifier for the caller; its form depends on the provider.

        - `user_agent: optional string or null`

      - `AttestedDeviceActor object`

        An attested mobile device authenticated via Apple App Attest.

        - `type: optional "attested_device_actor"`

          default: attested_device_actor

        - `external_client_id: string`

        - `kid_hash: string`

        - `ip_address: optional string or null`

        - `user_agent: optional string or null`

    - `mcp_directory_server_id: string`

      Tagged ID of the MCP directory listing

    - `id: optional string`

      Unique identifier for the activity e.g. 'activity_abcd1234'

    - `created_at: optional string`

      When this activity occurred.

      format: date-time

    - `organization_id: optional string or null`

      Organization ID this activity is associated with

    - `organization_uuid: optional string or null`

      Organization UUID where the activity occurred. Null when the activity is not tied to an organization (for example, login and logout events or calls to the Compliance API).

  - `McpDirectoryServerPublished object`

    The organization published its approved MCP directory listing.

    - `type: optional "mcp_directory_server_published"`

      default: mcp_directory_server_published

    - `actor: APIActor or UserActor or UnauthenticatedUserActor or 9 more`

      - `APIActor object`

        - `type: optional "api_actor"`

          default: api_actor

        - `api_key_id: string`

        - `ip_address: string`

        - `user_agent: string`

      - `UserActor object`

        - `type: optional "user_actor"`

          default: user_actor

        - `email_address: string`

          format: email

        - `ip_address: string`

        - `user_agent: string`

        - `user_id: string`

      - `UnauthenticatedUserActor object`

        - `type: optional "unauthenticated_user_actor"`

          default: unauthenticated_user_actor

        - `ip_address: string`

        - `user_agent: string`

        - `unauthenticated_email_address: optional string or null`

          format: email

      - `AnthropicActor object`

        - `type: optional "anthropic_actor"`

          default: anthropic_actor

        - `email_address: optional string or null`

          format: email

      - `SystemActor object`

        Automated background processing performed by Anthropic systems, acting
        without a user or customer credential.

        - `type: optional "system_actor"`

          default: system_actor

        - `service: optional string or null`

          Name of the automated process that performed the action, when known.

      - `AgentActor object`

        An agent acting under its own identity rather than a user's.

        - `type: optional "agent_actor"`

          default: agent_actor

        - `agent_id: string`

          The agent's ID, such as "cagt_01HX...".

      - `AdminAPIKeyActor object`

        - `type: optional "admin_api_key_actor"`

          default: admin_api_key_actor

        - `admin_api_key_id: string`

        - `ip_address: string`

        - `user_agent: string`

      - `ServiceAccountActor object`

        - `type: optional "service_account_actor"`

          default: service_account_actor

        - `ip_address: string`

        - `service_account_id: string`

        - `user_agent: string`

      - `ScimDirectorySyncActor object`

        - `type: optional "scim_directory_sync_actor"`

          default: scim_directory_sync_actor

        - `directory_id: string`

        - `workos_event_id: string`

        - `idp_connection_type: optional string or null`

      - `FederatedIdentityActor object`

        A federated external workload authenticated via a verified OIDC token.

        Carries the verified issuer, subject, and audience claims from the
        presented JWT.

        - `type: optional "federated_identity_actor"`

          default: federated_identity_actor

        - `issuer: string`

        - `subject: string`

        - `audience: optional array of string`

        - `ip_address: optional string or null`

        - `user_agent: optional string or null`

      - `FederatedActor object`

        An external identity asserted by a trusted provider — a cloud-provider
        gateway or a customer-registered federation issuer — acting without an
        Anthropic-provisioned account or service account.

        - `type: optional "federated_actor"`

          default: federated_actor

        - `provider: Aws or Azure or Gcp or Oidc`

          - `Aws object`

            Asserting party: the AWS account the organization is bound to.

            - `type: optional "aws"`

              default: aws

            - `account_id: string`

            - `signed_principal: string`

              The AWS-signed ARN of the IAM principal that requested the token.

          - `Azure object`

            Asserting party: the Azure subscription the organization is bound to.

            - `type: optional "azure"`

              default: azure

            - `subscription_id: string`

          - `Gcp object`

            Asserting party: the GCP project the organization is bound to.

            - `type: optional "gcp"`

              default: gcp

            - `project_number: string`

          - `Oidc object`

            Asserting party: a customer-registered OIDC federation issuer.

            - `type: optional "oidc"`

              default: oidc

            - `issuer: optional string or null`

              The federation issuer's URL. Null when the presented credential failed verification.

        - `ip_address: optional string or null`

        - `subject: optional string or null`

          The provider's verified identifier for the caller; its form depends on the provider.

        - `user_agent: optional string or null`

      - `AttestedDeviceActor object`

        An attested mobile device authenticated via Apple App Attest.

        - `type: optional "attested_device_actor"`

          default: attested_device_actor

        - `external_client_id: string`

        - `kid_hash: string`

        - `ip_address: optional string or null`

        - `user_agent: optional string or null`

    - `mcp_directory_server_id: string`

      Tagged ID of the MCP directory listing

    - `mcp_directory_server_name: string`

      Display name of the MCP directory listing

    - `id: optional string`

      Unique identifier for the activity e.g. 'activity_abcd1234'

    - `created_at: optional string`

      When this activity occurred.

      format: date-time

    - `organization_id: optional string or null`

      Organization ID this activity is associated with

    - `organization_uuid: optional string or null`

      Organization UUID where the activity occurred. Null when the activity is not tied to an organization (for example, login and logout events or calls to the Compliance API).

  - `McpDirectoryServerUpdated object`

    The organization changed its MCP directory listing.

    - `type: optional "mcp_directory_server_updated"`

      default: mcp_directory_server_updated

    - `action: "credential_cleared" or "credential_rotated" or "credential_set" or 4 more`

      What changed (values may be added over time): `edited` (the listing, or the information kept for its review, was saved; most edits to a published listing then wait for review), `submitted` (a draft listing was sent for review), `pending_edit_discarded` (an edit that was not yet published was discarded), `credential_set` (a sign-in credential was stored for the listing), `credential_rotated` (a stored credential was replaced) or `credential_cleared` (a stored credential was removed). When it isn't known what was stored before, `credential_set` can also mean a client ID that was already there, `credential_rotated` a credential stored for the first time, and `credential_cleared` a removal of something that wasn't there.

      - `"credential_cleared"`

      - `"credential_rotated"`

      - `"credential_set"`

      - `"edited"`

      - `"pending_edit_discarded"`

      - `"submitted"`

      - `"unspecified"`

    - `actor: APIActor or UserActor or UnauthenticatedUserActor or 9 more`

      - `APIActor object`

        - `type: optional "api_actor"`

          default: api_actor

        - `api_key_id: string`

        - `ip_address: string`

        - `user_agent: string`

      - `UserActor object`

        - `type: optional "user_actor"`

          default: user_actor

        - `email_address: string`

          format: email

        - `ip_address: string`

        - `user_agent: string`

        - `user_id: string`

      - `UnauthenticatedUserActor object`

        - `type: optional "unauthenticated_user_actor"`

          default: unauthenticated_user_actor

        - `ip_address: string`

        - `user_agent: string`

        - `unauthenticated_email_address: optional string or null`

          format: email

      - `AnthropicActor object`

        - `type: optional "anthropic_actor"`

          default: anthropic_actor

        - `email_address: optional string or null`

          format: email

      - `SystemActor object`

        Automated background processing performed by Anthropic systems, acting
        without a user or customer credential.

        - `type: optional "system_actor"`

          default: system_actor

        - `service: optional string or null`

          Name of the automated process that performed the action, when known.

      - `AgentActor object`

        An agent acting under its own identity rather than a user's.

        - `type: optional "agent_actor"`

          default: agent_actor

        - `agent_id: string`

          The agent's ID, such as "cagt_01HX...".

      - `AdminAPIKeyActor object`

        - `type: optional "admin_api_key_actor"`

          default: admin_api_key_actor

        - `admin_api_key_id: string`

        - `ip_address: string`

        - `user_agent: string`

      - `ServiceAccountActor object`

        - `type: optional "service_account_actor"`

          default: service_account_actor

        - `ip_address: string`

        - `service_account_id: string`

        - `user_agent: string`

      - `ScimDirectorySyncActor object`

        - `type: optional "scim_directory_sync_actor"`

          default: scim_directory_sync_actor

        - `directory_id: string`

        - `workos_event_id: string`

        - `idp_connection_type: optional string or null`

      - `FederatedIdentityActor object`

        A federated external workload authenticated via a verified OIDC token.

        Carries the verified issuer, subject, and audience claims from the
        presented JWT.

        - `type: optional "federated_identity_actor"`

          default: federated_identity_actor

        - `issuer: string`

        - `subject: string`

        - `audience: optional array of string`

        - `ip_address: optional string or null`

        - `user_agent: optional string or null`

      - `FederatedActor object`

        An external identity asserted by a trusted provider — a cloud-provider
        gateway or a customer-registered federation issuer — acting without an
        Anthropic-provisioned account or service account.

        - `type: optional "federated_actor"`

          default: federated_actor

        - `provider: Aws or Azure or Gcp or Oidc`

          - `Aws object`

            Asserting party: the AWS account the organization is bound to.

            - `type: optional "aws"`

              default: aws

            - `account_id: string`

            - `signed_principal: string`

              The AWS-signed ARN of the IAM principal that requested the token.

          - `Azure object`

            Asserting party: the Azure subscription the organization is bound to.

            - `type: optional "azure"`

              default: azure

            - `subscription_id: string`

          - `Gcp object`

            Asserting party: the GCP project the organization is bound to.

            - `type: optional "gcp"`

              default: gcp

            - `project_number: string`

          - `Oidc object`

            Asserting party: a customer-registered OIDC federation issuer.

            - `type: optional "oidc"`

              default: oidc

            - `issuer: optional string or null`

              The federation issuer's URL. Null when the presented credential failed verification.

        - `ip_address: optional string or null`

        - `subject: optional string or null`

          The provider's verified identifier for the caller; its form depends on the provider.

        - `user_agent: optional string or null`

      - `AttestedDeviceActor object`

        An attested mobile device authenticated via Apple App Attest.

        - `type: optional "attested_device_actor"`

          default: attested_device_actor

        - `external_client_id: string`

        - `kid_hash: string`

        - `ip_address: optional string or null`

        - `user_agent: optional string or null`

    - `mcp_directory_server_id: string`

      Tagged ID of the MCP directory listing

    - `id: optional string`

      Unique identifier for the activity e.g. 'activity_abcd1234'

    - `created_at: optional string`

      When this activity occurred.

      format: date-time

    - `credential_types: optional array of "client_id" or "client_secret" or "header" or "unspecified"`

      For a credential action, the kinds of credential that changed. Values, client IDs and header names aren't recorded.

      - `"client_id"`

      - `"client_secret"`

      - `"header"`

      - `"unspecified"`

    - `organization_id: optional string or null`

      Organization ID this activity is associated with

    - `organization_uuid: optional string or null`

      Organization UUID where the activity occurred. Null when the activity is not tied to an organization (for example, login and logout events or calls to the Compliance API).

  - `McpServerCreated object`

    An MCP server was added to the organization.

    - `type: optional "mcp_server_created"`

      default: mcp_server_created

    - `actor: APIActor or UserActor or UnauthenticatedUserActor or 9 more`

      - `APIActor object`

        - `type: optional "api_actor"`

          default: api_actor

        - `api_key_id: string`

        - `ip_address: string`

        - `user_agent: string`

      - `UserActor object`

        - `type: optional "user_actor"`

          default: user_actor

        - `email_address: string`

          format: email

        - `ip_address: string`

        - `user_agent: string`

        - `user_id: string`

      - `UnauthenticatedUserActor object`

        - `type: optional "unauthenticated_user_actor"`

          default: unauthenticated_user_actor

        - `ip_address: string`

        - `user_agent: string`

        - `unauthenticated_email_address: optional string or null`

          format: email

      - `AnthropicActor object`

        - `type: optional "anthropic_actor"`

          default: anthropic_actor

        - `email_address: optional string or null`

          format: email

      - `SystemActor object`

        Automated background processing performed by Anthropic systems, acting
        without a user or customer credential.

        - `type: optional "system_actor"`

          default: system_actor

        - `service: optional string or null`

          Name of the automated process that performed the action, when known.

      - `AgentActor object`

        An agent acting under its own identity rather than a user's.

        - `type: optional "agent_actor"`

          default: agent_actor

        - `agent_id: string`

          The agent's ID, such as "cagt_01HX...".

      - `AdminAPIKeyActor object`

        - `type: optional "admin_api_key_actor"`

          default: admin_api_key_actor

        - `admin_api_key_id: string`

        - `ip_address: string`

        - `user_agent: string`

      - `ServiceAccountActor object`

        - `type: optional "service_account_actor"`

          default: service_account_actor

        - `ip_address: string`

        - `service_account_id: string`

        - `user_agent: string`

      - `ScimDirectorySyncActor object`

        - `type: optional "scim_directory_sync_actor"`

          default: scim_directory_sync_actor

        - `directory_id: string`

        - `workos_event_id: string`

        - `idp_connection_type: optional string or null`

      - `FederatedIdentityActor object`

        A federated external workload authenticated via a verified OIDC token.

        Carries the verified issuer, subject, and audience claims from the
        presented JWT.

        - `type: optional "federated_identity_actor"`

          default: federated_identity_actor

        - `issuer: string`

        - `subject: string`

        - `audience: optional array of string`

        - `ip_address: optional string or null`

        - `user_agent: optional string or null`

      - `FederatedActor object`

        An external identity asserted by a trusted provider — a cloud-provider
        gateway or a customer-registered federation issuer — acting without an
        Anthropic-provisioned account or service account.

        - `type: optional "federated_actor"`

          default: federated_actor

        - `provider: Aws or Azure or Gcp or Oidc`

          - `Aws object`

            Asserting party: the AWS account the organization is bound to.

            - `type: optional "aws"`

              default: aws

            - `account_id: string`

            - `signed_principal: string`

              The AWS-signed ARN of the IAM principal that requested the token.

          - `Azure object`

            Asserting party: the Azure subscription the organization is bound to.

            - `type: optional "azure"`

              default: azure

            - `subscription_id: string`

          - `Gcp object`

            Asserting party: the GCP project the organization is bound to.

            - `type: optional "gcp"`

              default: gcp

            - `project_number: string`

          - `Oidc object`

            Asserting party: a customer-registered OIDC federation issuer.

            - `type: optional "oidc"`

              default: oidc

            - `issuer: optional string or null`

              The federation issuer's URL. Null when the presented credential failed verification.

        - `ip_address: optional string or null`

        - `subject: optional string or null`

          The provider's verified identifier for the caller; its form depends on the provider.

        - `user_agent: optional string or null`

      - `AttestedDeviceActor object`

        An attested mobile device authenticated via Apple App Attest.

        - `type: optional "attested_device_actor"`

          default: attested_device_actor

        - `external_client_id: string`

        - `kid_hash: string`

        - `ip_address: optional string or null`

        - `user_agent: optional string or null`

    - `mcp_server_id: string`

      Tagged ID of the MCP server

    - `mcp_server_name: string`

      Display name of the MCP server

    - `id: optional string`

      Unique identifier for the activity e.g. 'activity_abcd1234'

    - `attestations: optional array of object`

      Legal attestations given with this change, such as "safe_for_phi"; empty when the request carried none.

      - `type: string`

        Attestation type, such as "safe_for_phi" (acceptance of the HIPAA notice shown for the change).

      - `content_hash: string`

        Digest of the legal text that was accepted, identifying its version, as the actor's client reported it (not verified against a known document).

    - `auth_method_type: optional "no_auth" or "oauth" or "static_headers" or "unspecified" or null`

      How the connector authenticates, when the request declared it. Absent otherwise.

      - `"no_auth"`

      - `"oauth"`

      - `"static_headers"`

      - `"unspecified"`

    - `created_at: optional string`

      When this activity occurred.

      format: date-time

    - `header_count: optional number or null`

      How many request headers the request declared, when it declared an auth method or no auth. Absent otherwise.

    - `organization_id: optional string or null`

      Organization ID this activity is associated with

    - `organization_uuid: optional string or null`

      Organization UUID where the activity occurred. Null when the activity is not tied to an organization (for example, login and logout events or calls to the Compliance API).

  - `McpServerDeleted object`

    An MCP server was removed from the organization.

    - `type: optional "mcp_server_deleted"`

      default: mcp_server_deleted

    - `actor: APIActor or UserActor or UnauthenticatedUserActor or 9 more`

      - `APIActor object`

        - `type: optional "api_actor"`

          default: api_actor

        - `api_key_id: string`

        - `ip_address: string`

        - `user_agent: string`

      - `UserActor object`

        - `type: optional "user_actor"`

          default: user_actor

        - `email_address: string`

          format: email

        - `ip_address: string`

        - `user_agent: string`

        - `user_id: string`

      - `UnauthenticatedUserActor object`

        - `type: optional "unauthenticated_user_actor"`

          default: unauthenticated_user_actor

        - `ip_address: string`

        - `user_agent: string`

        - `unauthenticated_email_address: optional string or null`

          format: email

      - `AnthropicActor object`

        - `type: optional "anthropic_actor"`

          default: anthropic_actor

        - `email_address: optional string or null`

          format: email

      - `SystemActor object`

        Automated background processing performed by Anthropic systems, acting
        without a user or customer credential.

        - `type: optional "system_actor"`

          default: system_actor

        - `service: optional string or null`

          Name of the automated process that performed the action, when known.

      - `AgentActor object`

        An agent acting under its own identity rather than a user's.

        - `type: optional "agent_actor"`

          default: agent_actor

        - `agent_id: string`

          The agent's ID, such as "cagt_01HX...".

      - `AdminAPIKeyActor object`

        - `type: optional "admin_api_key_actor"`

          default: admin_api_key_actor

        - `admin_api_key_id: string`

        - `ip_address: string`

        - `user_agent: string`

      - `ServiceAccountActor object`

        - `type: optional "service_account_actor"`

          default: service_account_actor

        - `ip_address: string`

        - `service_account_id: string`

        - `user_agent: string`

      - `ScimDirectorySyncActor object`

        - `type: optional "scim_directory_sync_actor"`

          default: scim_directory_sync_actor

        - `directory_id: string`

        - `workos_event_id: string`

        - `idp_connection_type: optional string or null`

      - `FederatedIdentityActor object`

        A federated external workload authenticated via a verified OIDC token.

        Carries the verified issuer, subject, and audience claims from the
        presented JWT.

        - `type: optional "federated_identity_actor"`

          default: federated_identity_actor

        - `issuer: string`

        - `subject: string`

        - `audience: optional array of string`

        - `ip_address: optional string or null`

        - `user_agent: optional string or null`

      - `FederatedActor object`

        An external identity asserted by a trusted provider — a cloud-provider
        gateway or a customer-registered federation issuer — acting without an
        Anthropic-provisioned account or service account.

        - `type: optional "federated_actor"`

          default: federated_actor

        - `provider: Aws or Azure or Gcp or Oidc`

          - `Aws object`

            Asserting party: the AWS account the organization is bound to.

            - `type: optional "aws"`

              default: aws

            - `account_id: string`

            - `signed_principal: string`

              The AWS-signed ARN of the IAM principal that requested the token.

          - `Azure object`

            Asserting party: the Azure subscription the organization is bound to.

            - `type: optional "azure"`

              default: azure

            - `subscription_id: string`

          - `Gcp object`

            Asserting party: the GCP project the organization is bound to.

            - `type: optional "gcp"`

              default: gcp

            - `project_number: string`

          - `Oidc object`

            Asserting party: a customer-registered OIDC federation issuer.

            - `type: optional "oidc"`

              default: oidc

            - `issuer: optional string or null`

              The federation issuer's URL. Null when the presented credential failed verification.

        - `ip_address: optional string or null`

        - `subject: optional string or null`

          The provider's verified identifier for the caller; its form depends on the provider.

        - `user_agent: optional string or null`

      - `AttestedDeviceActor object`

        An attested mobile device authenticated via Apple App Attest.

        - `type: optional "attested_device_actor"`

          default: attested_device_actor

        - `external_client_id: string`

        - `kid_hash: string`

        - `ip_address: optional string or null`

        - `user_agent: optional string or null`

    - `mcp_server_id: string`

      Tagged ID of the MCP server

    - `mcp_server_name: string`

      Display name of the MCP server

    - `id: optional string`

      Unique identifier for the activity e.g. 'activity_abcd1234'

    - `created_at: optional string`

      When this activity occurred.

      format: date-time

    - `organization_id: optional string or null`

      Organization ID this activity is associated with

    - `organization_uuid: optional string or null`

      Organization UUID where the activity occurred. Null when the activity is not tied to an organization (for example, login and logout events or calls to the Compliance API).

  - `McpServerManagedAuthIssuerRegistered object`

    An administrator asked an MCP server's authorization server to trust an identity issuer for the organization's enterprise managed authorization (auto-connect); the event is recorded whether the server accepted the request, refused it or gave no clear answer. Most attempts that ended before Claude tried to send the request, for example because the administrator declined at the authorization server's sign-in page, are not recorded, and rarely an attempt that got further may also go unrecorded.

    - `type: optional "mcp_server_managed_auth_issuer_registered"`

      default: mcp_server_managed_auth_issuer_registered

    - `actor: APIActor or UserActor or UnauthenticatedUserActor or 9 more`

      - `APIActor object`

        - `type: optional "api_actor"`

          default: api_actor

        - `api_key_id: string`

        - `ip_address: string`

        - `user_agent: string`

      - `UserActor object`

        - `type: optional "user_actor"`

          default: user_actor

        - `email_address: string`

          format: email

        - `ip_address: string`

        - `user_agent: string`

        - `user_id: string`

      - `UnauthenticatedUserActor object`

        - `type: optional "unauthenticated_user_actor"`

          default: unauthenticated_user_actor

        - `ip_address: string`

        - `user_agent: string`

        - `unauthenticated_email_address: optional string or null`

          format: email

      - `AnthropicActor object`

        - `type: optional "anthropic_actor"`

          default: anthropic_actor

        - `email_address: optional string or null`

          format: email

      - `SystemActor object`

        Automated background processing performed by Anthropic systems, acting
        without a user or customer credential.

        - `type: optional "system_actor"`

          default: system_actor

        - `service: optional string or null`

          Name of the automated process that performed the action, when known.

      - `AgentActor object`

        An agent acting under its own identity rather than a user's.

        - `type: optional "agent_actor"`

          default: agent_actor

        - `agent_id: string`

          The agent's ID, such as "cagt_01HX...".

      - `AdminAPIKeyActor object`

        - `type: optional "admin_api_key_actor"`

          default: admin_api_key_actor

        - `admin_api_key_id: string`

        - `ip_address: string`

        - `user_agent: string`

      - `ServiceAccountActor object`

        - `type: optional "service_account_actor"`

          default: service_account_actor

        - `ip_address: string`

        - `service_account_id: string`

        - `user_agent: string`

      - `ScimDirectorySyncActor object`

        - `type: optional "scim_directory_sync_actor"`

          default: scim_directory_sync_actor

        - `directory_id: string`

        - `workos_event_id: string`

        - `idp_connection_type: optional string or null`

      - `FederatedIdentityActor object`

        A federated external workload authenticated via a verified OIDC token.

        Carries the verified issuer, subject, and audience claims from the
        presented JWT.

        - `type: optional "federated_identity_actor"`

          default: federated_identity_actor

        - `issuer: string`

        - `subject: string`

        - `audience: optional array of string`

        - `ip_address: optional string or null`

        - `user_agent: optional string or null`

      - `FederatedActor object`

        An external identity asserted by a trusted provider — a cloud-provider
        gateway or a customer-registered federation issuer — acting without an
        Anthropic-provisioned account or service account.

        - `type: optional "federated_actor"`

          default: federated_actor

        - `provider: Aws or Azure or Gcp or Oidc`

          - `Aws object`

            Asserting party: the AWS account the organization is bound to.

            - `type: optional "aws"`

              default: aws

            - `account_id: string`

            - `signed_principal: string`

              The AWS-signed ARN of the IAM principal that requested the token.

          - `Azure object`

            Asserting party: the Azure subscription the organization is bound to.

            - `type: optional "azure"`

              default: azure

            - `subscription_id: string`

          - `Gcp object`

            Asserting party: the GCP project the organization is bound to.

            - `type: optional "gcp"`

              default: gcp

            - `project_number: string`

          - `Oidc object`

            Asserting party: a customer-registered OIDC federation issuer.

            - `type: optional "oidc"`

              default: oidc

            - `issuer: optional string or null`

              The federation issuer's URL. Null when the presented credential failed verification.

        - `ip_address: optional string or null`

        - `subject: optional string or null`

          The provider's verified identifier for the caller; its form depends on the provider.

        - `user_agent: optional string or null`

      - `AttestedDeviceActor object`

        An attested mobile device authenticated via Apple App Attest.

        - `type: optional "attested_device_actor"`

          default: attested_device_actor

        - `external_client_id: string`

        - `kid_hash: string`

        - `ip_address: optional string or null`

        - `user_agent: optional string or null`

    - `managed_auth_mode: string`

      The managed-authorization mode of the request: "claude" (Claude-issued auth, where Claude issues the identity assertions) or "sso" (IdP-managed auth, where the organization's identity provider issues them).

    - `mcp_server_id: string`

      Tagged ID of the MCP server, for example "mcpsrv_01Ab...".

    - `outcome: "refused" or "success" or "unconfirmed" or "unspecified"`

      How the request ended. "success": the authorization server accepted the issuer. "refused": it answered with a refusal. "unconfirmed": no clear answer came back, so the issuer may or may not be trusted; to find out, ask the connected service behind the MCP server. "unspecified" is never emitted.

      - `"refused"`

      - `"success"`

      - `"unconfirmed"`

      - `"unspecified"`

    - `result_code: string`

      A more specific code for how the request ended. With outcome "success": "success". With "refused": "access_denied" or "issuer_in_use" (error codes the authorization server returned: it refused the request as not permitted, or reported that the issuer is already registered) or "authorization_server_rejected" (any other refusal). With "unconfirmed": "authorization_server_unavailable" (it could not be reached, did not answer in time, answered with a server error, or sent an answer too long to read), "authorization_server_redirected" (it answered with a redirect, which is not followed), "authorization_server_invalid_response" (its answer could not be understood) or "internal_error" (an error at Anthropic, so it is not known whether the request was sent). Values may be added over time; treat an unrecognized value according to outcome.

    - `id: optional string`

      Unique identifier for the activity e.g. 'activity_abcd1234'

    - `correlation_id: optional string or null`

      An opaque identifier customers can quote when contacting Anthropic support about this request.

    - `created_at: optional string`

      When this activity occurred.

      format: date-time

    - `identity_assertion_issuer: optional string or null`

      The issuer the authorization server was asked to trust: Claude's issuer for the organization in "claude" mode, or the issuer of the organization's identity provider in "sso" mode. Always present when outcome is "success"; otherwise only when the request may have reached the authorization server.

    - `mcp_server_name: optional string or null`

      The MCP server's display name at the time of the request, when available.

    - `organization_id: optional string or null`

      Organization ID this activity is associated with

    - `organization_uuid: optional string or null`

      Organization UUID where the activity occurred. Null when the activity is not tied to an organization (for example, login and logout events or calls to the Compliance API).

  - `McpServerManagedAuthTokenExchanged object`

    A user attempted to obtain an access token for an MCP server via enterprise managed authorization (auto-connect). This event reports the outcomes of attempted token exchanges. Repeated failures with the same cause may be reported once until the cause changes, and requests refused before a token exchange is attempted are not reported, except the "connector_scope_not_granted" and "identity_assertion_refused" failures described under error_type.

    - `type: optional "mcp_server_managed_auth_token_exchanged"`

      default: mcp_server_managed_auth_token_exchanged

    - `actor: APIActor or UserActor or UnauthenticatedUserActor or 9 more`

      - `APIActor object`

        - `type: optional "api_actor"`

          default: api_actor

        - `api_key_id: string`

        - `ip_address: string`

        - `user_agent: string`

      - `UserActor object`

        - `type: optional "user_actor"`

          default: user_actor

        - `email_address: string`

          format: email

        - `ip_address: string`

        - `user_agent: string`

        - `user_id: string`

      - `UnauthenticatedUserActor object`

        - `type: optional "unauthenticated_user_actor"`

          default: unauthenticated_user_actor

        - `ip_address: string`

        - `user_agent: string`

        - `unauthenticated_email_address: optional string or null`

          format: email

      - `AnthropicActor object`

        - `type: optional "anthropic_actor"`

          default: anthropic_actor

        - `email_address: optional string or null`

          format: email

      - `SystemActor object`

        Automated background processing performed by Anthropic systems, acting
        without a user or customer credential.

        - `type: optional "system_actor"`

          default: system_actor

        - `service: optional string or null`

          Name of the automated process that performed the action, when known.

      - `AgentActor object`

        An agent acting under its own identity rather than a user's.

        - `type: optional "agent_actor"`

          default: agent_actor

        - `agent_id: string`

          The agent's ID, such as "cagt_01HX...".

      - `AdminAPIKeyActor object`

        - `type: optional "admin_api_key_actor"`

          default: admin_api_key_actor

        - `admin_api_key_id: string`

        - `ip_address: string`

        - `user_agent: string`

      - `ServiceAccountActor object`

        - `type: optional "service_account_actor"`

          default: service_account_actor

        - `ip_address: string`

        - `service_account_id: string`

        - `user_agent: string`

      - `ScimDirectorySyncActor object`

        - `type: optional "scim_directory_sync_actor"`

          default: scim_directory_sync_actor

        - `directory_id: string`

        - `workos_event_id: string`

        - `idp_connection_type: optional string or null`

      - `FederatedIdentityActor object`

        A federated external workload authenticated via a verified OIDC token.

        Carries the verified issuer, subject, and audience claims from the
        presented JWT.

        - `type: optional "federated_identity_actor"`

          default: federated_identity_actor

        - `issuer: string`

        - `subject: string`

        - `audience: optional array of string`

        - `ip_address: optional string or null`

        - `user_agent: optional string or null`

      - `FederatedActor object`

        An external identity asserted by a trusted provider — a cloud-provider
        gateway or a customer-registered federation issuer — acting without an
        Anthropic-provisioned account or service account.

        - `type: optional "federated_actor"`

          default: federated_actor

        - `provider: Aws or Azure or Gcp or Oidc`

          - `Aws object`

            Asserting party: the AWS account the organization is bound to.

            - `type: optional "aws"`

              default: aws

            - `account_id: string`

            - `signed_principal: string`

              The AWS-signed ARN of the IAM principal that requested the token.

          - `Azure object`

            Asserting party: the Azure subscription the organization is bound to.

            - `type: optional "azure"`

              default: azure

            - `subscription_id: string`

          - `Gcp object`

            Asserting party: the GCP project the organization is bound to.

            - `type: optional "gcp"`

              default: gcp

            - `project_number: string`

          - `Oidc object`

            Asserting party: a customer-registered OIDC federation issuer.

            - `type: optional "oidc"`

              default: oidc

            - `issuer: optional string or null`

              The federation issuer's URL. Null when the presented credential failed verification.

        - `ip_address: optional string or null`

        - `subject: optional string or null`

          The provider's verified identifier for the caller; its form depends on the provider.

        - `user_agent: optional string or null`

      - `AttestedDeviceActor object`

        An attested mobile device authenticated via Apple App Attest.

        - `type: optional "attested_device_actor"`

          default: attested_device_actor

        - `external_client_id: string`

        - `kid_hash: string`

        - `ip_address: optional string or null`

        - `user_agent: optional string or null`

    - `managed_auth_mode: string`

      The managed-authorization mode used for the exchange: "claude" (Claude-issued auth, where Claude issues the identity assertion) or "sso" (IdP-managed auth, where the organization's identity provider issues it).

    - `mcp_server_id: string`

      The MCP server the exchange was attempted for, e.g. "mcpsrv_01Ab...".

    - `id: optional string`

      Unique identifier for the activity e.g. 'activity_abcd1234'

    - `assertion_jti: optional string or null`

      The JWT ID of the identity assertion presented to the authorization server, when one was issued, for cross-reference with the logs of the identity provider or the authorization server.

    - `authorization_server_issuer: optional string or null`

      The issuer identifier of the authorization server the exchange was attempted against.

    - `correlation_id: optional string or null`

      An opaque identifier customers can quote when contacting Anthropic support about this exchange.

    - `created_at: optional string`

      When this activity occurred.

      format: date-time

    - `error_subtype: optional string or null`

      A more specific classification of the failure, when available. For authorization-server rejections this is the OAuth error code the server returned (for example "invalid_grant"); for identity-provider rejections this is the error code the identity provider returned; for refused identity assertions, which occur with Claude-issued auth unless noted, this is a reason code: "not_org_member" (the user's membership in the organization could not be confirmed), "email_missing" (the user's account has no email address), "email_unsupported" (the user's email address has a non-ASCII character), "audience_not_pinned" (no authorization server is confirmed for the MCP server, for example because its URL was changed; see authorization_server_issuer on mcp_server_managed_auth_updated), "audience_changed" (the authorization server's issuer identifier is no longer the confirmed one), "audience_invalid" (Claude does not issue assertions for that issuer identifier, for example because it is not a plain https URL on a public host name), "audience_anthropic_host" (that issuer identifier is on a host that Anthropic controls) or "connector_on_tunnel" (managed authorization is not available at the MCP server's URL, for example because the server is reached through an MCP tunnel; this can also occur with IdP-managed auth). Values may be added over time; treat an unrecognized value as a generic failure.

    - `error_type: optional string or null`

      A short classification of why the exchange failed, when outcome is "failure". Values include "authorization_server_rejected", "authorization_server_unavailable", "identity_provider_rejected", "sso_session_invalid", "sso_connection_unsupported", "connector_scope_not_granted" and "identity_assertion_refused". The last two are refusals made before a token exchange was attempted: "connector_scope_not_granted" means the organization's role configuration grants no scopes on this connector; "identity_assertion_refused" means no identity assertion could be issued for this user and server (for example, the user's membership in the organization could not be confirmed, or the MCP server's authorization server is not the one an administrator confirmed), and is reported when access the user already had could not be renewed and, depending on the reason, when first connecting; error_subtype names the reason. Values may be added over time; treat an unrecognized value as a generic failure.

    - `mcp_server_name: optional string or null`

      The MCP server's display name at the time of the exchange, when available.

    - `organization_id: optional string or null`

      Organization ID this activity is associated with

    - `organization_uuid: optional string or null`

      Organization UUID where the activity occurred. Null when the activity is not tied to an organization (for example, login and logout events or calls to the Compliance API).

    - `outcome: optional string or null`

      Whether the token exchange succeeded ("success") or was rejected ("failure").

  - `McpServerManagedAuthUpdated object`

    An MCP server's enterprise managed authorization (auto-connect) settings were set, changed, or cleared, including when they were supplied while the server was being added or edited. Fields without a "previous_" prefix describe the settings after the change and are null when the server has no managed authorization settings afterwards; "previous_" fields describe the settings before the change and are null when the server had none before (always the case for a newly added server).

    - `type: optional "mcp_server_managed_auth_updated"`

      default: mcp_server_managed_auth_updated

    - `actor: APIActor or UserActor or UnauthenticatedUserActor or 9 more`

      - `APIActor object`

        - `type: optional "api_actor"`

          default: api_actor

        - `api_key_id: string`

        - `ip_address: string`

        - `user_agent: string`

      - `UserActor object`

        - `type: optional "user_actor"`

          default: user_actor

        - `email_address: string`

          format: email

        - `ip_address: string`

        - `user_agent: string`

        - `user_id: string`

      - `UnauthenticatedUserActor object`

        - `type: optional "unauthenticated_user_actor"`

          default: unauthenticated_user_actor

        - `ip_address: string`

        - `user_agent: string`

        - `unauthenticated_email_address: optional string or null`

          format: email

      - `AnthropicActor object`

        - `type: optional "anthropic_actor"`

          default: anthropic_actor

        - `email_address: optional string or null`

          format: email

      - `SystemActor object`

        Automated background processing performed by Anthropic systems, acting
        without a user or customer credential.

        - `type: optional "system_actor"`

          default: system_actor

        - `service: optional string or null`

          Name of the automated process that performed the action, when known.

      - `AgentActor object`

        An agent acting under its own identity rather than a user's.

        - `type: optional "agent_actor"`

          default: agent_actor

        - `agent_id: string`

          The agent's ID, such as "cagt_01HX...".

      - `AdminAPIKeyActor object`

        - `type: optional "admin_api_key_actor"`

          default: admin_api_key_actor

        - `admin_api_key_id: string`

        - `ip_address: string`

        - `user_agent: string`

      - `ServiceAccountActor object`

        - `type: optional "service_account_actor"`

          default: service_account_actor

        - `ip_address: string`

        - `service_account_id: string`

        - `user_agent: string`

      - `ScimDirectorySyncActor object`

        - `type: optional "scim_directory_sync_actor"`

          default: scim_directory_sync_actor

        - `directory_id: string`

        - `workos_event_id: string`

        - `idp_connection_type: optional string or null`

      - `FederatedIdentityActor object`

        A federated external workload authenticated via a verified OIDC token.

        Carries the verified issuer, subject, and audience claims from the
        presented JWT.

        - `type: optional "federated_identity_actor"`

          default: federated_identity_actor

        - `issuer: string`

        - `subject: string`

        - `audience: optional array of string`

        - `ip_address: optional string or null`

        - `user_agent: optional string or null`

      - `FederatedActor object`

        An external identity asserted by a trusted provider — a cloud-provider
        gateway or a customer-registered federation issuer — acting without an
        Anthropic-provisioned account or service account.

        - `type: optional "federated_actor"`

          default: federated_actor

        - `provider: Aws or Azure or Gcp or Oidc`

          - `Aws object`

            Asserting party: the AWS account the organization is bound to.

            - `type: optional "aws"`

              default: aws

            - `account_id: string`

            - `signed_principal: string`

              The AWS-signed ARN of the IAM principal that requested the token.

          - `Azure object`

            Asserting party: the Azure subscription the organization is bound to.

            - `type: optional "azure"`

              default: azure

            - `subscription_id: string`

          - `Gcp object`

            Asserting party: the GCP project the organization is bound to.

            - `type: optional "gcp"`

              default: gcp

            - `project_number: string`

          - `Oidc object`

            Asserting party: a customer-registered OIDC federation issuer.

            - `type: optional "oidc"`

              default: oidc

            - `issuer: optional string or null`

              The federation issuer's URL. Null when the presented credential failed verification.

        - `ip_address: optional string or null`

        - `subject: optional string or null`

          The provider's verified identifier for the caller; its form depends on the provider.

        - `user_agent: optional string or null`

      - `AttestedDeviceActor object`

        An attested mobile device authenticated via Apple App Attest.

        - `type: optional "attested_device_actor"`

          default: attested_device_actor

        - `external_client_id: string`

        - `kid_hash: string`

        - `ip_address: optional string or null`

        - `user_agent: optional string or null`

    - `mcp_server_id: string`

      Tagged ID of the MCP server

    - `mcp_server_name: string`

      Display name of the MCP server

    - `id: optional string`

      Unique identifier for the activity e.g. 'activity_abcd1234'

    - `allowed_scopes: optional string or null`

      The OAuth scopes managed authorization may request for the server after the change, as a space-delimited list. Null when no scope restriction is configured (or the server has no managed authorization settings); an empty string when the restriction permits no scopes.

    - `authorization_server_issuer: optional string or null`

      The issuer identifier of the authorization server an administrator has confirmed for the server's managed authorization, after the change. Used with Claude-issued auth (managed_auth_mode "claude"), where identity assertions for the server are issued only to this authorization server. Null when none is confirmed: always in other modes, and with Claude-issued auth, for example, after the server's URL changes, until an administrator confirms one again.

    - `built_in_roles_included: optional boolean or null`

      Whether, after the change, managed authorization extends to members who hold one of the organization's built-in roles (such as User, Admin, or Owner) rather than a custom role, in addition to members whose custom role grants it. This describes whom managed authorization reaches and is reported on every change, independent of how built-in role access is configured.

    - `created_at: optional string`

      When this activity occurred.

      format: date-time

    - `individual_auth_enabled: optional boolean or null`

      Whether members may authorize the server individually, through their own sign-in and consent, after the change.

    - `managed_auth_enabled: optional boolean or null`

      Whether managed authorization is enabled for the server after the change, so that members whose role permits it are authorized with an identity assertion issued on their behalf; managed_auth_mode says who issues it.

    - `managed_auth_mode: optional string or null`

      The managed-authorization mode after the change: who issues the identity assertion presented on members' behalf. "claude" (Claude-issued auth) means Claude; "sso" (IdP-managed auth) means the organization's identity provider. Recorded whenever managed authorization settings exist, whether or not managed authorization is enabled; null when the server has no managed authorization settings after the change.

    - `mcp_server_url: optional string or null`

      Origin (scheme, host and port, the default port omitted) of the MCP server at the time of the change; the path is never included. Null when not available, and on activities recorded before this field was limited to the origin.

    - `organization_id: optional string or null`

      Organization ID this activity is associated with

    - `organization_uuid: optional string or null`

      Organization UUID where the activity occurred. Null when the activity is not tied to an organization (for example, login and logout events or calls to the Compliance API).

    - `partner_tenant_id: optional string or null`

      The organization's tenant ID at the connected service behind the MCP server, as set by an administrator in the Tenant ID field of the server's managed authorization setup, after the change. Used with Claude-issued auth (managed_auth_mode "claude"), where it is included in identity assertions so the connected service can route them to the organization's tenant. Null when none is set, which is always the case in other modes.

    - `previous_allowed_scopes: optional string or null`

      The OAuth scope restriction before the change, as a space-delimited list; null when no scope restriction was configured.

    - `previous_authorization_server_issuer: optional string or null`

      The confirmed authorization server issuer before the change; null when none was confirmed.

    - `previous_built_in_roles_included: optional boolean or null`

      Whether managed authorization extended to members holding one of the organization's built-in roles before the change.

    - `previous_individual_auth_enabled: optional boolean or null`

      Whether members could authorize the server individually before the change.

    - `previous_managed_auth_enabled: optional boolean or null`

      Whether managed authorization was enabled for the server before the change.

    - `previous_partner_tenant_id: optional string or null`

      The tenant ID at the connected service before the change; null when none was set.

  - `McpServerUpdated object`

    An MCP server's configuration was updated.

    - `type: optional "mcp_server_updated"`

      default: mcp_server_updated

    - `actor: APIActor or UserActor or UnauthenticatedUserActor or 9 more`

      - `APIActor object`

        - `type: optional "api_actor"`

          default: api_actor

        - `api_key_id: string`

        - `ip_address: string`

        - `user_agent: string`

      - `UserActor object`

        - `type: optional "user_actor"`

          default: user_actor

        - `email_address: string`

          format: email

        - `ip_address: string`

        - `user_agent: string`

        - `user_id: string`

      - `UnauthenticatedUserActor object`

        - `type: optional "unauthenticated_user_actor"`

          default: unauthenticated_user_actor

        - `ip_address: string`

        - `user_agent: string`

        - `unauthenticated_email_address: optional string or null`

          format: email

      - `AnthropicActor object`

        - `type: optional "anthropic_actor"`

          default: anthropic_actor

        - `email_address: optional string or null`

          format: email

      - `SystemActor object`

        Automated background processing performed by Anthropic systems, acting
        without a user or customer credential.

        - `type: optional "system_actor"`

          default: system_actor

        - `service: optional string or null`

          Name of the automated process that performed the action, when known.

      - `AgentActor object`

        An agent acting under its own identity rather than a user's.

        - `type: optional "agent_actor"`

          default: agent_actor

        - `agent_id: string`

          The agent's ID, such as "cagt_01HX...".

      - `AdminAPIKeyActor object`

        - `type: optional "admin_api_key_actor"`

          default: admin_api_key_actor

        - `admin_api_key_id: string`

        - `ip_address: string`

        - `user_agent: string`

      - `ServiceAccountActor object`

        - `type: optional "service_account_actor"`

          default: service_account_actor

        - `ip_address: string`

        - `service_account_id: string`

        - `user_agent: string`

      - `ScimDirectorySyncActor object`

        - `type: optional "scim_directory_sync_actor"`

          default: scim_directory_sync_actor

        - `directory_id: string`

        - `workos_event_id: string`

        - `idp_connection_type: optional string or null`

      - `FederatedIdentityActor object`

        A federated external workload authenticated via a verified OIDC token.

        Carries the verified issuer, subject, and audience claims from the
        presented JWT.

        - `type: optional "federated_identity_actor"`

          default: federated_identity_actor

        - `issuer: string`

        - `subject: string`

        - `audience: optional array of string`

        - `ip_address: optional string or null`

        - `user_agent: optional string or null`

      - `FederatedActor object`

        An external identity asserted by a trusted provider — a cloud-provider
        gateway or a customer-registered federation issuer — acting without an
        Anthropic-provisioned account or service account.

        - `type: optional "federated_actor"`

          default: federated_actor

        - `provider: Aws or Azure or Gcp or Oidc`

          - `Aws object`

            Asserting party: the AWS account the organization is bound to.

            - `type: optional "aws"`

              default: aws

            - `account_id: string`

            - `signed_principal: string`

              The AWS-signed ARN of the IAM principal that requested the token.

          - `Azure object`

            Asserting party: the Azure subscription the organization is bound to.

            - `type: optional "azure"`

              default: azure

            - `subscription_id: string`

          - `Gcp object`

            Asserting party: the GCP project the organization is bound to.

            - `type: optional "gcp"`

              default: gcp

            - `project_number: string`

          - `Oidc object`

            Asserting party: a customer-registered OIDC federation issuer.

            - `type: optional "oidc"`

              default: oidc

            - `issuer: optional string or null`

              The federation issuer's URL. Null when the presented credential failed verification.

        - `ip_address: optional string or null`

        - `subject: optional string or null`

          The provider's verified identifier for the caller; its form depends on the provider.

        - `user_agent: optional string or null`

      - `AttestedDeviceActor object`

        An attested mobile device authenticated via Apple App Attest.

        - `type: optional "attested_device_actor"`

          default: attested_device_actor

        - `external_client_id: string`

        - `kid_hash: string`

        - `ip_address: optional string or null`

        - `user_agent: optional string or null`

    - `mcp_server_id: string`

      Tagged ID of the MCP server

    - `mcp_server_name: string`

      Display name of the MCP server

    - `id: optional string`

      Unique identifier for the activity e.g. 'activity_abcd1234'

    - `attestations: optional array of object`

      Legal attestations given with this change, such as "safe_for_phi"; empty when the request carried none.

      - `type: string`

        Attestation type, such as "safe_for_phi" (acceptance of the HIPAA notice shown for the change).

      - `content_hash: string`

        Digest of the legal text that was accepted, identifying its version, as the actor's client reported it (not verified against a known document).

    - `created_at: optional string`

      When this activity occurred.

      format: date-time

    - `organization_id: optional string or null`

      Organization ID this activity is associated with

    - `organization_uuid: optional string or null`

      Organization UUID where the activity occurred. Null when the activity is not tied to an organization (for example, login and logout events or calls to the Compliance API).

  - `McpToolPolicyUpdated object`

    The permission restriction for an MCP tool was set or cleared.

    - `type: optional "mcp_tool_policy_updated"`

      default: mcp_tool_policy_updated

    - `actor: APIActor or UserActor or UnauthenticatedUserActor or 9 more`

      - `APIActor object`

        - `type: optional "api_actor"`

          default: api_actor

        - `api_key_id: string`

        - `ip_address: string`

        - `user_agent: string`

      - `UserActor object`

        - `type: optional "user_actor"`

          default: user_actor

        - `email_address: string`

          format: email

        - `ip_address: string`

        - `user_agent: string`

        - `user_id: string`

      - `UnauthenticatedUserActor object`

        - `type: optional "unauthenticated_user_actor"`

          default: unauthenticated_user_actor

        - `ip_address: string`

        - `user_agent: string`

        - `unauthenticated_email_address: optional string or null`

          format: email

      - `AnthropicActor object`

        - `type: optional "anthropic_actor"`

          default: anthropic_actor

        - `email_address: optional string or null`

          format: email

      - `SystemActor object`

        Automated background processing performed by Anthropic systems, acting
        without a user or customer credential.

        - `type: optional "system_actor"`

          default: system_actor

        - `service: optional string or null`

          Name of the automated process that performed the action, when known.

      - `AgentActor object`

        An agent acting under its own identity rather than a user's.

        - `type: optional "agent_actor"`

          default: agent_actor

        - `agent_id: string`

          The agent's ID, such as "cagt_01HX...".

      - `AdminAPIKeyActor object`

        - `type: optional "admin_api_key_actor"`

          default: admin_api_key_actor

        - `admin_api_key_id: string`

        - `ip_address: string`

        - `user_agent: string`

      - `ServiceAccountActor object`

        - `type: optional "service_account_actor"`

          default: service_account_actor

        - `ip_address: string`

        - `service_account_id: string`

        - `user_agent: string`

      - `ScimDirectorySyncActor object`

        - `type: optional "scim_directory_sync_actor"`

          default: scim_directory_sync_actor

        - `directory_id: string`

        - `workos_event_id: string`

        - `idp_connection_type: optional string or null`

      - `FederatedIdentityActor object`

        A federated external workload authenticated via a verified OIDC token.

        Carries the verified issuer, subject, and audience claims from the
        presented JWT.

        - `type: optional "federated_identity_actor"`

          default: federated_identity_actor

        - `issuer: string`

        - `subject: string`

        - `audience: optional array of string`

        - `ip_address: optional string or null`

        - `user_agent: optional string or null`

      - `FederatedActor object`

        An external identity asserted by a trusted provider — a cloud-provider
        gateway or a customer-registered federation issuer — acting without an
        Anthropic-provisioned account or service account.

        - `type: optional "federated_actor"`

          default: federated_actor

        - `provider: Aws or Azure or Gcp or Oidc`

          - `Aws object`

            Asserting party: the AWS account the organization is bound to.

            - `type: optional "aws"`

              default: aws

            - `account_id: string`

            - `signed_principal: string`

              The AWS-signed ARN of the IAM principal that requested the token.

          - `Azure object`

            Asserting party: the Azure subscription the organization is bound to.

            - `type: optional "azure"`

              default: azure

            - `subscription_id: string`

          - `Gcp object`

            Asserting party: the GCP project the organization is bound to.

            - `type: optional "gcp"`

              default: gcp

            - `project_number: string`

          - `Oidc object`

            Asserting party: a customer-registered OIDC federation issuer.

            - `type: optional "oidc"`

              default: oidc

            - `issuer: optional string or null`

              The federation issuer's URL. Null when the presented credential failed verification.

        - `ip_address: optional string or null`

        - `subject: optional string or null`

          The provider's verified identifier for the caller; its form depends on the provider.

        - `user_agent: optional string or null`

      - `AttestedDeviceActor object`

        An attested mobile device authenticated via Apple App Attest.

        - `type: optional "attested_device_actor"`

          default: attested_device_actor

        - `external_client_id: string`

        - `kid_hash: string`

        - `ip_address: optional string or null`

        - `user_agent: optional string or null`

    - `mcp_server_id: string`

      Tagged ID of the MCP server

    - `mcp_server_name: string`

      Display name of the MCP server

    - `tool_name: string`

      Tool name (or '*' for the MCP-server-wide default)

    - `id: optional string`

      Unique identifier for the activity e.g. 'activity_abcd1234'

    - `action: optional "reenabled" or "unspecified" or null`

      "reenabled" when the change lifted the organization-wide block on the server (the block a HIPAA configuration places); unset for any other restriction change.

      - `"reenabled"`

      - `"unspecified"`

    - `attestations: optional array of object`

      Legal attestations given with this change, such as "safe_for_phi"; empty when the request carried none (a server that already carries one is not asked again).

      - `type: string`

        Attestation type, such as "safe_for_phi" (acceptance of the HIPAA notice shown for the change).

      - `content_hash: string`

        Digest of the legal text that was accepted, identifying its version, as the actor's client reported it (not verified against a known document).

    - `created_at: optional string`

      When this activity occurred.

      format: date-time

    - `max_permission: optional string or null`

      New max_permission value ('allow' | 'ask' | 'blocked'), or null when cleared

    - `organization_id: optional string or null`

      Organization ID this activity is associated with

    - `organization_uuid: optional string or null`

      Organization UUID where the activity occurred. Null when the activity is not tied to an organization (for example, login and logout events or calls to the Compliance API).

  - `MeetingAssistantAccessFailed object`

    A request to start or stop the Claude Meetings assistant was refused.

    - `type: optional "meeting_assistant_access_failed"`

      default: meeting_assistant_access_failed

    - `actor: APIActor or UserActor or UnauthenticatedUserActor or 9 more`

      - `APIActor object`

        - `type: optional "api_actor"`

          default: api_actor

        - `api_key_id: string`

        - `ip_address: string`

        - `user_agent: string`

      - `UserActor object`

        - `type: optional "user_actor"`

          default: user_actor

        - `email_address: string`

          format: email

        - `ip_address: string`

        - `user_agent: string`

        - `user_id: string`

      - `UnauthenticatedUserActor object`

        - `type: optional "unauthenticated_user_actor"`

          default: unauthenticated_user_actor

        - `ip_address: string`

        - `user_agent: string`

        - `unauthenticated_email_address: optional string or null`

          format: email

      - `AnthropicActor object`

        - `type: optional "anthropic_actor"`

          default: anthropic_actor

        - `email_address: optional string or null`

          format: email

      - `SystemActor object`

        Automated background processing performed by Anthropic systems, acting
        without a user or customer credential.

        - `type: optional "system_actor"`

          default: system_actor

        - `service: optional string or null`

          Name of the automated process that performed the action, when known.

      - `AgentActor object`

        An agent acting under its own identity rather than a user's.

        - `type: optional "agent_actor"`

          default: agent_actor

        - `agent_id: string`

          The agent's ID, such as "cagt_01HX...".

      - `AdminAPIKeyActor object`

        - `type: optional "admin_api_key_actor"`

          default: admin_api_key_actor

        - `admin_api_key_id: string`

        - `ip_address: string`

        - `user_agent: string`

      - `ServiceAccountActor object`

        - `type: optional "service_account_actor"`

          default: service_account_actor

        - `ip_address: string`

        - `service_account_id: string`

        - `user_agent: string`

      - `ScimDirectorySyncActor object`

        - `type: optional "scim_directory_sync_actor"`

          default: scim_directory_sync_actor

        - `directory_id: string`

        - `workos_event_id: string`

        - `idp_connection_type: optional string or null`

      - `FederatedIdentityActor object`

        A federated external workload authenticated via a verified OIDC token.

        Carries the verified issuer, subject, and audience claims from the
        presented JWT.

        - `type: optional "federated_identity_actor"`

          default: federated_identity_actor

        - `issuer: string`

        - `subject: string`

        - `audience: optional array of string`

        - `ip_address: optional string or null`

        - `user_agent: optional string or null`

      - `FederatedActor object`

        An external identity asserted by a trusted provider — a cloud-provider
        gateway or a customer-registered federation issuer — acting without an
        Anthropic-provisioned account or service account.

        - `type: optional "federated_actor"`

          default: federated_actor

        - `provider: Aws or Azure or Gcp or Oidc`

          - `Aws object`

            Asserting party: the AWS account the organization is bound to.

            - `type: optional "aws"`

              default: aws

            - `account_id: string`

            - `signed_principal: string`

              The AWS-signed ARN of the IAM principal that requested the token.

          - `Azure object`

            Asserting party: the Azure subscription the organization is bound to.

            - `type: optional "azure"`

              default: azure

            - `subscription_id: string`

          - `Gcp object`

            Asserting party: the GCP project the organization is bound to.

            - `type: optional "gcp"`

              default: gcp

            - `project_number: string`

          - `Oidc object`

            Asserting party: a customer-registered OIDC federation issuer.

            - `type: optional "oidc"`

              default: oidc

            - `issuer: optional string or null`

              The federation issuer's URL. Null when the presented credential failed verification.

        - `ip_address: optional string or null`

        - `subject: optional string or null`

          The provider's verified identifier for the caller; its form depends on the provider.

        - `user_agent: optional string or null`

      - `AttestedDeviceActor object`

        An attested mobile device authenticated via Apple App Attest.

        - `type: optional "attested_device_actor"`

          default: attested_device_actor

        - `external_client_id: string`

        - `kid_hash: string`

        - `ip_address: optional string or null`

        - `user_agent: optional string or null`

    - `reason: "external_attendees" or "feature_disabled" or "not_authorized" or 3 more`

      Why the request was refused.

      - `"external_attendees"`

      - `"feature_disabled"`

      - `"not_authorized"`

      - `"restricted_org"`

      - `"unspecified"`

      - `"unverifiable"`

    - `id: optional string`

      Unique identifier for the activity e.g. 'activity_abcd1234'

    - `created_at: optional string`

      When this activity occurred.

      format: date-time

    - `organization_id: optional string or null`

      Organization ID this activity is associated with

    - `organization_uuid: optional string or null`

      Organization UUID where the activity occurred. Null when the activity is not tied to an organization (for example, login and logout events or calls to the Compliance API).

  - `MeetingAssistantStarted object`

    The Claude Meetings assistant was started for a meeting on a member's behalf, to join as a separate participant and write its notes to a Claude project.

    - `type: optional "meeting_assistant_started"`

      default: meeting_assistant_started

    - `actor: APIActor or UserActor or UnauthenticatedUserActor or 9 more`

      - `APIActor object`

        - `type: optional "api_actor"`

          default: api_actor

        - `api_key_id: string`

        - `ip_address: string`

        - `user_agent: string`

      - `UserActor object`

        - `type: optional "user_actor"`

          default: user_actor

        - `email_address: string`

          format: email

        - `ip_address: string`

        - `user_agent: string`

        - `user_id: string`

      - `UnauthenticatedUserActor object`

        - `type: optional "unauthenticated_user_actor"`

          default: unauthenticated_user_actor

        - `ip_address: string`

        - `user_agent: string`

        - `unauthenticated_email_address: optional string or null`

          format: email

      - `AnthropicActor object`

        - `type: optional "anthropic_actor"`

          default: anthropic_actor

        - `email_address: optional string or null`

          format: email

      - `SystemActor object`

        Automated background processing performed by Anthropic systems, acting
        without a user or customer credential.

        - `type: optional "system_actor"`

          default: system_actor

        - `service: optional string or null`

          Name of the automated process that performed the action, when known.

      - `AgentActor object`

        An agent acting under its own identity rather than a user's.

        - `type: optional "agent_actor"`

          default: agent_actor

        - `agent_id: string`

          The agent's ID, such as "cagt_01HX...".

      - `AdminAPIKeyActor object`

        - `type: optional "admin_api_key_actor"`

          default: admin_api_key_actor

        - `admin_api_key_id: string`

        - `ip_address: string`

        - `user_agent: string`

      - `ServiceAccountActor object`

        - `type: optional "service_account_actor"`

          default: service_account_actor

        - `ip_address: string`

        - `service_account_id: string`

        - `user_agent: string`

      - `ScimDirectorySyncActor object`

        - `type: optional "scim_directory_sync_actor"`

          default: scim_directory_sync_actor

        - `directory_id: string`

        - `workos_event_id: string`

        - `idp_connection_type: optional string or null`

      - `FederatedIdentityActor object`

        A federated external workload authenticated via a verified OIDC token.

        Carries the verified issuer, subject, and audience claims from the
        presented JWT.

        - `type: optional "federated_identity_actor"`

          default: federated_identity_actor

        - `issuer: string`

        - `subject: string`

        - `audience: optional array of string`

        - `ip_address: optional string or null`

        - `user_agent: optional string or null`

      - `FederatedActor object`

        An external identity asserted by a trusted provider — a cloud-provider
        gateway or a customer-registered federation issuer — acting without an
        Anthropic-provisioned account or service account.

        - `type: optional "federated_actor"`

          default: federated_actor

        - `provider: Aws or Azure or Gcp or Oidc`

          - `Aws object`

            Asserting party: the AWS account the organization is bound to.

            - `type: optional "aws"`

              default: aws

            - `account_id: string`

            - `signed_principal: string`

              The AWS-signed ARN of the IAM principal that requested the token.

          - `Azure object`

            Asserting party: the Azure subscription the organization is bound to.

            - `type: optional "azure"`

              default: azure

            - `subscription_id: string`

          - `Gcp object`

            Asserting party: the GCP project the organization is bound to.

            - `type: optional "gcp"`

              default: gcp

            - `project_number: string`

          - `Oidc object`

            Asserting party: a customer-registered OIDC federation issuer.

            - `type: optional "oidc"`

              default: oidc

            - `issuer: optional string or null`

              The federation issuer's URL. Null when the presented credential failed verification.

        - `ip_address: optional string or null`

        - `subject: optional string or null`

          The provider's verified identifier for the caller; its form depends on the provider.

        - `user_agent: optional string or null`

      - `AttestedDeviceActor object`

        An attested mobile device authenticated via Apple App Attest.

        - `type: optional "attested_device_actor"`

          default: attested_device_actor

        - `external_client_id: string`

        - `kid_hash: string`

        - `ip_address: optional string or null`

        - `user_agent: optional string or null`

    - `attested_internal: boolean`

      Whether the member's app stated that everyone in the meeting belongs to the organization: the member confirmed it, or the app checked the invitation. Always false for `scheduled` starts and for starts the app sent by itself.

    - `invite_audience: "has_external" or "not_checked" or "unknown" or 2 more`

      What the calendar invitation said about who was invited: `verified_internal`, `has_external`, `unknown` or `not_checked`.

      - `"has_external"`

      - `"not_checked"`

      - `"unknown"`

      - `"unspecified"`

      - `"verified_internal"`

    - `meeting_assistant_id: string`

      Tagged ID of this run of the meeting assistant, e.g. "mtas_01HX...".

    - `start_path: "scheduled" or "session" or "unspecified"`

      How the assistant was asked to join: `session` (sent from the member's own app) or `scheduled` (joined from the member's calendar).

      - `"scheduled"`

      - `"session"`

      - `"unspecified"`

    - `id: optional string`

      Unique identifier for the activity e.g. 'activity_abcd1234'

    - `claude_project_id: optional string or null`

      Tagged ID of the Claude project the meeting's notes are written to, e.g. "claude_proj_01HX..."; absent when the start failed before the assistant was tied to a project.

    - `created_at: optional string`

      When this activity occurred.

      format: date-time

    - `meeting_digest: optional string or null`

      Keyed hash of the meeting's code or ID: the same on every record of this organization that carries it, for that code or ID. This record does not carry the meeting link.

    - `organization_id: optional string or null`

      Organization ID this activity is associated with

    - `organization_uuid: optional string or null`

      Organization UUID where the activity occurred. Null when the activity is not tied to an organization (for example, login and logout events or calls to the Compliance API).

  - `MeetingAssistantStopped object`

    The Claude Meetings assistant was stopped by a member or by the service.

    - `type: optional "meeting_assistant_stopped"`

      default: meeting_assistant_stopped

    - `actor: APIActor or UserActor or UnauthenticatedUserActor or 9 more`

      - `APIActor object`

        - `type: optional "api_actor"`

          default: api_actor

        - `api_key_id: string`

        - `ip_address: string`

        - `user_agent: string`

      - `UserActor object`

        - `type: optional "user_actor"`

          default: user_actor

        - `email_address: string`

          format: email

        - `ip_address: string`

        - `user_agent: string`

        - `user_id: string`

      - `UnauthenticatedUserActor object`

        - `type: optional "unauthenticated_user_actor"`

          default: unauthenticated_user_actor

        - `ip_address: string`

        - `user_agent: string`

        - `unauthenticated_email_address: optional string or null`

          format: email

      - `AnthropicActor object`

        - `type: optional "anthropic_actor"`

          default: anthropic_actor

        - `email_address: optional string or null`

          format: email

      - `SystemActor object`

        Automated background processing performed by Anthropic systems, acting
        without a user or customer credential.

        - `type: optional "system_actor"`

          default: system_actor

        - `service: optional string or null`

          Name of the automated process that performed the action, when known.

      - `AgentActor object`

        An agent acting under its own identity rather than a user's.

        - `type: optional "agent_actor"`

          default: agent_actor

        - `agent_id: string`

          The agent's ID, such as "cagt_01HX...".

      - `AdminAPIKeyActor object`

        - `type: optional "admin_api_key_actor"`

          default: admin_api_key_actor

        - `admin_api_key_id: string`

        - `ip_address: string`

        - `user_agent: string`

      - `ServiceAccountActor object`

        - `type: optional "service_account_actor"`

          default: service_account_actor

        - `ip_address: string`

        - `service_account_id: string`

        - `user_agent: string`

      - `ScimDirectorySyncActor object`

        - `type: optional "scim_directory_sync_actor"`

          default: scim_directory_sync_actor

        - `directory_id: string`

        - `workos_event_id: string`

        - `idp_connection_type: optional string or null`

      - `FederatedIdentityActor object`

        A federated external workload authenticated via a verified OIDC token.

        Carries the verified issuer, subject, and audience claims from the
        presented JWT.

        - `type: optional "federated_identity_actor"`

          default: federated_identity_actor

        - `issuer: string`

        - `subject: string`

        - `audience: optional array of string`

        - `ip_address: optional string or null`

        - `user_agent: optional string or null`

      - `FederatedActor object`

        An external identity asserted by a trusted provider — a cloud-provider
        gateway or a customer-registered federation issuer — acting without an
        Anthropic-provisioned account or service account.

        - `type: optional "federated_actor"`

          default: federated_actor

        - `provider: Aws or Azure or Gcp or Oidc`

          - `Aws object`

            Asserting party: the AWS account the organization is bound to.

            - `type: optional "aws"`

              default: aws

            - `account_id: string`

            - `signed_principal: string`

              The AWS-signed ARN of the IAM principal that requested the token.

          - `Azure object`

            Asserting party: the Azure subscription the organization is bound to.

            - `type: optional "azure"`

              default: azure

            - `subscription_id: string`

          - `Gcp object`

            Asserting party: the GCP project the organization is bound to.

            - `type: optional "gcp"`

              default: gcp

            - `project_number: string`

          - `Oidc object`

            Asserting party: a customer-registered OIDC federation issuer.

            - `type: optional "oidc"`

              default: oidc

            - `issuer: optional string or null`

              The federation issuer's URL. Null when the presented credential failed verification.

        - `ip_address: optional string or null`

        - `subject: optional string or null`

          The provider's verified identifier for the caller; its form depends on the provider.

        - `user_agent: optional string or null`

      - `AttestedDeviceActor object`

        An attested mobile device authenticated via Apple App Attest.

        - `type: optional "attested_device_actor"`

          default: attested_device_actor

        - `external_client_id: string`

        - `kid_hash: string`

        - `ip_address: optional string or null`

        - `user_agent: optional string or null`

    - `meeting_assistant_id: string`

      Tagged ID of the run of the meeting assistant that was stopped, e.g. "mtas_01HX...".

    - `id: optional string`

      Unique identifier for the activity e.g. 'activity_abcd1234'

    - `cause: optional "asked_to_leave" or "participants_not_verified" or "service_ended" or "unspecified" or null`

      Why the service stopped the assistant: `asked_to_leave` when someone in the call asked it to leave, `participants_not_verified` when it found someone outside the organization or could not read the participant list, `service_ended` for its other reasons, or `unspecified` for a reason that has no published value yet; absent when a member stopped it from the app.

      - `"asked_to_leave"`

      - `"participants_not_verified"`

      - `"service_ended"`

      - `"unspecified"`

    - `claude_project_id: optional string or null`

      Tagged ID of the Claude project the meeting's notes are written to, e.g. "claude_proj_01HX..."; absent when the assistant had not yet been tied to a project.

    - `created_at: optional string`

      When this activity occurred.

      format: date-time

    - `meeting_digest: optional string or null`

      Keyed hash of the meeting's code or ID, as on meeting_assistant_started.

    - `organization_id: optional string or null`

      Organization ID this activity is associated with

    - `organization_uuid: optional string or null`

      Organization UUID where the activity occurred. Null when the activity is not tied to an organization (for example, login and logout events or calls to the Compliance API).

  - `MeetingAssistantUpdated object`

    The Claude Meetings assistant joined a meeting, did not join it or left it, was asked to pause or resume, or was told whether to treat an external guest as a colleague in the meeting.

    - `type: optional "meeting_assistant_updated"`

      default: meeting_assistant_updated

    - `action: "ended" or "guest_trust_removed" or "guest_trusted" or 5 more`

      What changed: `joined`, `join_failed`, `ended`, `paused`, `resumed`, `guest_trusted` or `guest_trust_removed`. `paused` and `resumed` record the request, which may not take effect; the actor of `paused` is the system when someone in the meeting asked the assistant itself to pause.

      - `"ended"`

      - `"guest_trust_removed"`

      - `"guest_trusted"`

      - `"join_failed"`

      - `"joined"`

      - `"paused"`

      - `"resumed"`

      - `"unspecified"`

    - `actor: APIActor or UserActor or UnauthenticatedUserActor or 9 more`

      - `APIActor object`

        - `type: optional "api_actor"`

          default: api_actor

        - `api_key_id: string`

        - `ip_address: string`

        - `user_agent: string`

      - `UserActor object`

        - `type: optional "user_actor"`

          default: user_actor

        - `email_address: string`

          format: email

        - `ip_address: string`

        - `user_agent: string`

        - `user_id: string`

      - `UnauthenticatedUserActor object`

        - `type: optional "unauthenticated_user_actor"`

          default: unauthenticated_user_actor

        - `ip_address: string`

        - `user_agent: string`

        - `unauthenticated_email_address: optional string or null`

          format: email

      - `AnthropicActor object`

        - `type: optional "anthropic_actor"`

          default: anthropic_actor

        - `email_address: optional string or null`

          format: email

      - `SystemActor object`

        Automated background processing performed by Anthropic systems, acting
        without a user or customer credential.

        - `type: optional "system_actor"`

          default: system_actor

        - `service: optional string or null`

          Name of the automated process that performed the action, when known.

      - `AgentActor object`

        An agent acting under its own identity rather than a user's.

        - `type: optional "agent_actor"`

          default: agent_actor

        - `agent_id: string`

          The agent's ID, such as "cagt_01HX...".

      - `AdminAPIKeyActor object`

        - `type: optional "admin_api_key_actor"`

          default: admin_api_key_actor

        - `admin_api_key_id: string`

        - `ip_address: string`

        - `user_agent: string`

      - `ServiceAccountActor object`

        - `type: optional "service_account_actor"`

          default: service_account_actor

        - `ip_address: string`

        - `service_account_id: string`

        - `user_agent: string`

      - `ScimDirectorySyncActor object`

        - `type: optional "scim_directory_sync_actor"`

          default: scim_directory_sync_actor

        - `directory_id: string`

        - `workos_event_id: string`

        - `idp_connection_type: optional string or null`

      - `FederatedIdentityActor object`

        A federated external workload authenticated via a verified OIDC token.

        Carries the verified issuer, subject, and audience claims from the
        presented JWT.

        - `type: optional "federated_identity_actor"`

          default: federated_identity_actor

        - `issuer: string`

        - `subject: string`

        - `audience: optional array of string`

        - `ip_address: optional string or null`

        - `user_agent: optional string or null`

      - `FederatedActor object`

        An external identity asserted by a trusted provider — a cloud-provider
        gateway or a customer-registered federation issuer — acting without an
        Anthropic-provisioned account or service account.

        - `type: optional "federated_actor"`

          default: federated_actor

        - `provider: Aws or Azure or Gcp or Oidc`

          - `Aws object`

            Asserting party: the AWS account the organization is bound to.

            - `type: optional "aws"`

              default: aws

            - `account_id: string`

            - `signed_principal: string`

              The AWS-signed ARN of the IAM principal that requested the token.

          - `Azure object`

            Asserting party: the Azure subscription the organization is bound to.

            - `type: optional "azure"`

              default: azure

            - `subscription_id: string`

          - `Gcp object`

            Asserting party: the GCP project the organization is bound to.

            - `type: optional "gcp"`

              default: gcp

            - `project_number: string`

          - `Oidc object`

            Asserting party: a customer-registered OIDC federation issuer.

            - `type: optional "oidc"`

              default: oidc

            - `issuer: optional string or null`

              The federation issuer's URL. Null when the presented credential failed verification.

        - `ip_address: optional string or null`

        - `subject: optional string or null`

          The provider's verified identifier for the caller; its form depends on the provider.

        - `user_agent: optional string or null`

      - `AttestedDeviceActor object`

        An attested mobile device authenticated via Apple App Attest.

        - `type: optional "attested_device_actor"`

          default: attested_device_actor

        - `external_client_id: string`

        - `kid_hash: string`

        - `ip_address: optional string or null`

        - `user_agent: optional string or null`

    - `meeting_assistant_id: string`

      Tagged ID of this run of the meeting assistant, e.g. "mtas_01HX...".

    - `id: optional string`

      Unique identifier for the activity e.g. 'activity_abcd1234'

    - `claude_project_id: optional string or null`

      Tagged ID of the Claude project the meeting's notes are written to, e.g. "claude_proj_01HX..."; absent when the assistant was not tied to a project.

    - `created_at: optional string`

      When this activity occurred.

      format: date-time

    - `join_failure_reason: optional "assistant_error" or "audio_check_failed" or "not_admitted" or 4 more or null`

      Why the assistant did not join; set only when `action` is `join_failed`.

      - `"assistant_error"`

      - `"audio_check_failed"`

      - `"not_admitted"`

      - `"stopped_before_join"`

      - `"unspecified"`

      - `"verification_challenge"`

      - `"wrong_account"`

    - `leave_cause: optional "asked_to_leave" or "meeting_ended" or "meeting_idle" or 6 more or null`

      Why the assistant left; set only when `action` is `ended`.

      - `"asked_to_leave"`

      - `"meeting_ended"`

      - `"meeting_idle"`

      - `"notice_not_posted"`

      - `"participants_not_verified"`

      - `"removed_by_host"`

      - `"service_ended"`

      - `"stop_requested"`

      - `"unspecified"`

    - `meeting_digest: optional string or null`

      Keyed hash of the meeting's code or ID, as on meeting_assistant_started.

    - `organization_id: optional string or null`

      Organization ID this activity is associated with

    - `organization_uuid: optional string or null`

      Organization UUID where the activity occurred. Null when the activity is not tied to an organization (for example, login and logout events or calls to the Compliance API).

    - `trusted_guest_id: optional string or null`

      Tagged ID of the guest, as on meeting_trusted_guest_added; set only when `action` is `guest_trusted` or `guest_trust_removed`, and absent for a guest who has no lasting ID, such as someone who joined by phone.

  - `MeetingNotesDistributed object`

    The Claude Meetings assistant's notes of a meeting were distributed after the meeting, or could not be.

    - `type: optional "meeting_notes_distributed"`

      default: meeting_notes_distributed

    - `actor: APIActor or UserActor or UnauthenticatedUserActor or 9 more`

      - `APIActor object`

        - `type: optional "api_actor"`

          default: api_actor

        - `api_key_id: string`

        - `ip_address: string`

        - `user_agent: string`

      - `UserActor object`

        - `type: optional "user_actor"`

          default: user_actor

        - `email_address: string`

          format: email

        - `ip_address: string`

        - `user_agent: string`

        - `user_id: string`

      - `UnauthenticatedUserActor object`

        - `type: optional "unauthenticated_user_actor"`

          default: unauthenticated_user_actor

        - `ip_address: string`

        - `user_agent: string`

        - `unauthenticated_email_address: optional string or null`

          format: email

      - `AnthropicActor object`

        - `type: optional "anthropic_actor"`

          default: anthropic_actor

        - `email_address: optional string or null`

          format: email

      - `SystemActor object`

        Automated background processing performed by Anthropic systems, acting
        without a user or customer credential.

        - `type: optional "system_actor"`

          default: system_actor

        - `service: optional string or null`

          Name of the automated process that performed the action, when known.

      - `AgentActor object`

        An agent acting under its own identity rather than a user's.

        - `type: optional "agent_actor"`

          default: agent_actor

        - `agent_id: string`

          The agent's ID, such as "cagt_01HX...".

      - `AdminAPIKeyActor object`

        - `type: optional "admin_api_key_actor"`

          default: admin_api_key_actor

        - `admin_api_key_id: string`

        - `ip_address: string`

        - `user_agent: string`

      - `ServiceAccountActor object`

        - `type: optional "service_account_actor"`

          default: service_account_actor

        - `ip_address: string`

        - `service_account_id: string`

        - `user_agent: string`

      - `ScimDirectorySyncActor object`

        - `type: optional "scim_directory_sync_actor"`

          default: scim_directory_sync_actor

        - `directory_id: string`

        - `workos_event_id: string`

        - `idp_connection_type: optional string or null`

      - `FederatedIdentityActor object`

        A federated external workload authenticated via a verified OIDC token.

        Carries the verified issuer, subject, and audience claims from the
        presented JWT.

        - `type: optional "federated_identity_actor"`

          default: federated_identity_actor

        - `issuer: string`

        - `subject: string`

        - `audience: optional array of string`

        - `ip_address: optional string or null`

        - `user_agent: optional string or null`

      - `FederatedActor object`

        An external identity asserted by a trusted provider — a cloud-provider
        gateway or a customer-registered federation issuer — acting without an
        Anthropic-provisioned account or service account.

        - `type: optional "federated_actor"`

          default: federated_actor

        - `provider: Aws or Azure or Gcp or Oidc`

          - `Aws object`

            Asserting party: the AWS account the organization is bound to.

            - `type: optional "aws"`

              default: aws

            - `account_id: string`

            - `signed_principal: string`

              The AWS-signed ARN of the IAM principal that requested the token.

          - `Azure object`

            Asserting party: the Azure subscription the organization is bound to.

            - `type: optional "azure"`

              default: azure

            - `subscription_id: string`

          - `Gcp object`

            Asserting party: the GCP project the organization is bound to.

            - `type: optional "gcp"`

              default: gcp

            - `project_number: string`

          - `Oidc object`

            Asserting party: a customer-registered OIDC federation issuer.

            - `type: optional "oidc"`

              default: oidc

            - `issuer: optional string or null`

              The federation issuer's URL. Null when the presented credential failed verification.

        - `ip_address: optional string or null`

        - `subject: optional string or null`

          The provider's verified identifier for the caller; its form depends on the provider.

        - `user_agent: optional string or null`

      - `AttestedDeviceActor object`

        An attested mobile device authenticated via Apple App Attest.

        - `type: optional "attested_device_actor"`

          default: attested_device_actor

        - `external_client_id: string`

        - `kid_hash: string`

        - `ip_address: optional string or null`

        - `user_agent: optional string or null`

    - `claude_project_id: string`

      Tagged ID of the Claude project the meeting's notes are written to, e.g. "claude_proj_01HX..."; the same project the meeting's other records name.

    - `destination: "email" or "unspecified"`

      Where the notes were sent.

      - `"email"`

      - `"unspecified"`

    - `meeting_assistant_id: string`

      Tagged ID of the run of the meeting assistant whose notes these are, e.g. "mtas_01HX...".

    - `outcome: "failed" or "not_sent" or "sent" or "unspecified"`

      Whether they were sent.

      - `"failed"`

      - `"not_sent"`

      - `"sent"`

      - `"unspecified"`

    - `visibility: "owner_only" or "recipients" or "unspecified"`

      Who the notes were addressed to.

      - `"owner_only"`

      - `"recipients"`

      - `"unspecified"`

    - `id: optional string`

      Unique identifier for the activity e.g. 'activity_abcd1234'

    - `created_at: optional string`

      When this activity occurred.

      format: date-time

    - `organization_id: optional string or null`

      Organization ID this activity is associated with

    - `organization_uuid: optional string or null`

      Organization UUID where the activity occurred. Null when the activity is not tied to an organization (for example, login and logout events or calls to the Compliance API).

    - `recipient_count: optional number or null`

      How many people the notes were sent to.

  - `MeetingTrustedGuestAdded object`

    A member added an external guest to their list of trusted guests for meetings.

    - `type: optional "meeting_trusted_guest_added"`

      default: meeting_trusted_guest_added

    - `actor: APIActor or UserActor or UnauthenticatedUserActor or 9 more`

      - `APIActor object`

        - `type: optional "api_actor"`

          default: api_actor

        - `api_key_id: string`

        - `ip_address: string`

        - `user_agent: string`

      - `UserActor object`

        - `type: optional "user_actor"`

          default: user_actor

        - `email_address: string`

          format: email

        - `ip_address: string`

        - `user_agent: string`

        - `user_id: string`

      - `UnauthenticatedUserActor object`

        - `type: optional "unauthenticated_user_actor"`

          default: unauthenticated_user_actor

        - `ip_address: string`

        - `user_agent: string`

        - `unauthenticated_email_address: optional string or null`

          format: email

      - `AnthropicActor object`

        - `type: optional "anthropic_actor"`

          default: anthropic_actor

        - `email_address: optional string or null`

          format: email

      - `SystemActor object`

        Automated background processing performed by Anthropic systems, acting
        without a user or customer credential.

        - `type: optional "system_actor"`

          default: system_actor

        - `service: optional string or null`

          Name of the automated process that performed the action, when known.

      - `AgentActor object`

        An agent acting under its own identity rather than a user's.

        - `type: optional "agent_actor"`

          default: agent_actor

        - `agent_id: string`

          The agent's ID, such as "cagt_01HX...".

      - `AdminAPIKeyActor object`

        - `type: optional "admin_api_key_actor"`

          default: admin_api_key_actor

        - `admin_api_key_id: string`

        - `ip_address: string`

        - `user_agent: string`

      - `ServiceAccountActor object`

        - `type: optional "service_account_actor"`

          default: service_account_actor

        - `ip_address: string`

        - `service_account_id: string`

        - `user_agent: string`

      - `ScimDirectorySyncActor object`

        - `type: optional "scim_directory_sync_actor"`

          default: scim_directory_sync_actor

        - `directory_id: string`

        - `workos_event_id: string`

        - `idp_connection_type: optional string or null`

      - `FederatedIdentityActor object`

        A federated external workload authenticated via a verified OIDC token.

        Carries the verified issuer, subject, and audience claims from the
        presented JWT.

        - `type: optional "federated_identity_actor"`

          default: federated_identity_actor

        - `issuer: string`

        - `subject: string`

        - `audience: optional array of string`

        - `ip_address: optional string or null`

        - `user_agent: optional string or null`

      - `FederatedActor object`

        An external identity asserted by a trusted provider — a cloud-provider
        gateway or a customer-registered federation issuer — acting without an
        Anthropic-provisioned account or service account.

        - `type: optional "federated_actor"`

          default: federated_actor

        - `provider: Aws or Azure or Gcp or Oidc`

          - `Aws object`

            Asserting party: the AWS account the organization is bound to.

            - `type: optional "aws"`

              default: aws

            - `account_id: string`

            - `signed_principal: string`

              The AWS-signed ARN of the IAM principal that requested the token.

          - `Azure object`

            Asserting party: the Azure subscription the organization is bound to.

            - `type: optional "azure"`

              default: azure

            - `subscription_id: string`

          - `Gcp object`

            Asserting party: the GCP project the organization is bound to.

            - `type: optional "gcp"`

              default: gcp

            - `project_number: string`

          - `Oidc object`

            Asserting party: a customer-registered OIDC federation issuer.

            - `type: optional "oidc"`

              default: oidc

            - `issuer: optional string or null`

              The federation issuer's URL. Null when the presented credential failed verification.

        - `ip_address: optional string or null`

        - `subject: optional string or null`

          The provider's verified identifier for the caller; its form depends on the provider.

        - `user_agent: optional string or null`

      - `AttestedDeviceActor object`

        An attested mobile device authenticated via Apple App Attest.

        - `type: optional "attested_device_actor"`

          default: attested_device_actor

        - `external_client_id: string`

        - `kid_hash: string`

        - `ip_address: optional string or null`

        - `user_agent: optional string or null`

    - `trusted_guest_id: string`

      Tagged ID of the guest, e.g. "mttg_01HX...": the same for every record of the same guest in this organization.

    - `id: optional string`

      Unique identifier for the activity e.g. 'activity_abcd1234'

    - `created_at: optional string`

      When this activity occurred.

      format: date-time

    - `organization_id: optional string or null`

      Organization ID this activity is associated with

    - `organization_uuid: optional string or null`

      Organization UUID where the activity occurred. Null when the activity is not tied to an organization (for example, login and logout events or calls to the Compliance API).

  - `MeetingTrustedGuestRemoved object`

    A member removed an external guest from their list of trusted guests for meetings.

    - `type: optional "meeting_trusted_guest_removed"`

      default: meeting_trusted_guest_removed

    - `actor: APIActor or UserActor or UnauthenticatedUserActor or 9 more`

      - `APIActor object`

        - `type: optional "api_actor"`

          default: api_actor

        - `api_key_id: string`

        - `ip_address: string`

        - `user_agent: string`

      - `UserActor object`

        - `type: optional "user_actor"`

          default: user_actor

        - `email_address: string`

          format: email

        - `ip_address: string`

        - `user_agent: string`

        - `user_id: string`

      - `UnauthenticatedUserActor object`

        - `type: optional "unauthenticated_user_actor"`

          default: unauthenticated_user_actor

        - `ip_address: string`

        - `user_agent: string`

        - `unauthenticated_email_address: optional string or null`

          format: email

      - `AnthropicActor object`

        - `type: optional "anthropic_actor"`

          default: anthropic_actor

        - `email_address: optional string or null`

          format: email

      - `SystemActor object`

        Automated background processing performed by Anthropic systems, acting
        without a user or customer credential.

        - `type: optional "system_actor"`

          default: system_actor

        - `service: optional string or null`

          Name of the automated process that performed the action, when known.

      - `AgentActor object`

        An agent acting under its own identity rather than a user's.

        - `type: optional "agent_actor"`

          default: agent_actor

        - `agent_id: string`

          The agent's ID, such as "cagt_01HX...".

      - `AdminAPIKeyActor object`

        - `type: optional "admin_api_key_actor"`

          default: admin_api_key_actor

        - `admin_api_key_id: string`

        - `ip_address: string`

        - `user_agent: string`

      - `ServiceAccountActor object`

        - `type: optional "service_account_actor"`

          default: service_account_actor

        - `ip_address: string`

        - `service_account_id: string`

        - `user_agent: string`

      - `ScimDirectorySyncActor object`

        - `type: optional "scim_directory_sync_actor"`

          default: scim_directory_sync_actor

        - `directory_id: string`

        - `workos_event_id: string`

        - `idp_connection_type: optional string or null`

      - `FederatedIdentityActor object`

        A federated external workload authenticated via a verified OIDC token.

        Carries the verified issuer, subject, and audience claims from the
        presented JWT.

        - `type: optional "federated_identity_actor"`

          default: federated_identity_actor

        - `issuer: string`

        - `subject: string`

        - `audience: optional array of string`

        - `ip_address: optional string or null`

        - `user_agent: optional string or null`

      - `FederatedActor object`

        An external identity asserted by a trusted provider — a cloud-provider
        gateway or a customer-registered federation issuer — acting without an
        Anthropic-provisioned account or service account.

        - `type: optional "federated_actor"`

          default: federated_actor

        - `provider: Aws or Azure or Gcp or Oidc`

          - `Aws object`

            Asserting party: the AWS account the organization is bound to.

            - `type: optional "aws"`

              default: aws

            - `account_id: string`

            - `signed_principal: string`

              The AWS-signed ARN of the IAM principal that requested the token.

          - `Azure object`

            Asserting party: the Azure subscription the organization is bound to.

            - `type: optional "azure"`

              default: azure

            - `subscription_id: string`

          - `Gcp object`

            Asserting party: the GCP project the organization is bound to.

            - `type: optional "gcp"`

              default: gcp

            - `project_number: string`

          - `Oidc object`

            Asserting party: a customer-registered OIDC federation issuer.

            - `type: optional "oidc"`

              default: oidc

            - `issuer: optional string or null`

              The federation issuer's URL. Null when the presented credential failed verification.

        - `ip_address: optional string or null`

        - `subject: optional string or null`

          The provider's verified identifier for the caller; its form depends on the provider.

        - `user_agent: optional string or null`

      - `AttestedDeviceActor object`

        An attested mobile device authenticated via Apple App Attest.

        - `type: optional "attested_device_actor"`

          default: attested_device_actor

        - `external_client_id: string`

        - `kid_hash: string`

        - `ip_address: optional string or null`

        - `user_agent: optional string or null`

    - `trusted_guest_id: string`

      Tagged ID of the guest, as on meeting_trusted_guest_added.

    - `id: optional string`

      Unique identifier for the activity e.g. 'activity_abcd1234'

    - `created_at: optional string`

      When this activity occurred.

      format: date-time

    - `organization_id: optional string or null`

      Organization ID this activity is associated with

    - `organization_uuid: optional string or null`

      Organization UUID where the activity occurred. Null when the activity is not tied to an organization (for example, login and logout events or calls to the Compliance API).

  - `OrgAnalyticsAPICapabilityUpdated object`

    Organization analytics_api capability was enabled or disabled.

    - `type: optional "org_analytics_api_capability_updated"`

      default: org_analytics_api_capability_updated

    - `actor: APIActor or UserActor or UnauthenticatedUserActor or 9 more`

      - `APIActor object`

        - `type: optional "api_actor"`

          default: api_actor

        - `api_key_id: string`

        - `ip_address: string`

        - `user_agent: string`

      - `UserActor object`

        - `type: optional "user_actor"`

          default: user_actor

        - `email_address: string`

          format: email

        - `ip_address: string`

        - `user_agent: string`

        - `user_id: string`

      - `UnauthenticatedUserActor object`

        - `type: optional "unauthenticated_user_actor"`

          default: unauthenticated_user_actor

        - `ip_address: string`

        - `user_agent: string`

        - `unauthenticated_email_address: optional string or null`

          format: email

      - `AnthropicActor object`

        - `type: optional "anthropic_actor"`

          default: anthropic_actor

        - `email_address: optional string or null`

          format: email

      - `SystemActor object`

        Automated background processing performed by Anthropic systems, acting
        without a user or customer credential.

        - `type: optional "system_actor"`

          default: system_actor

        - `service: optional string or null`

          Name of the automated process that performed the action, when known.

      - `AgentActor object`

        An agent acting under its own identity rather than a user's.

        - `type: optional "agent_actor"`

          default: agent_actor

        - `agent_id: string`

          The agent's ID, such as "cagt_01HX...".

      - `AdminAPIKeyActor object`

        - `type: optional "admin_api_key_actor"`

          default: admin_api_key_actor

        - `admin_api_key_id: string`

        - `ip_address: string`

        - `user_agent: string`

      - `ServiceAccountActor object`

        - `type: optional "service_account_actor"`

          default: service_account_actor

        - `ip_address: string`

        - `service_account_id: string`

        - `user_agent: string`

      - `ScimDirectorySyncActor object`

        - `type: optional "scim_directory_sync_actor"`

          default: scim_directory_sync_actor

        - `directory_id: string`

        - `workos_event_id: string`

        - `idp_connection_type: optional string or null`

      - `FederatedIdentityActor object`

        A federated external workload authenticated via a verified OIDC token.

        Carries the verified issuer, subject, and audience claims from the
        presented JWT.

        - `type: optional "federated_identity_actor"`

          default: federated_identity_actor

        - `issuer: string`

        - `subject: string`

        - `audience: optional array of string`

        - `ip_address: optional string or null`

        - `user_agent: optional string or null`

      - `FederatedActor object`

        An external identity asserted by a trusted provider — a cloud-provider
        gateway or a customer-registered federation issuer — acting without an
        Anthropic-provisioned account or service account.

        - `type: optional "federated_actor"`

          default: federated_actor

        - `provider: Aws or Azure or Gcp or Oidc`

          - `Aws object`

            Asserting party: the AWS account the organization is bound to.

            - `type: optional "aws"`

              default: aws

            - `account_id: string`

            - `signed_principal: string`

              The AWS-signed ARN of the IAM principal that requested the token.

          - `Azure object`

            Asserting party: the Azure subscription the organization is bound to.

            - `type: optional "azure"`

              default: azure

            - `subscription_id: string`

          - `Gcp object`

            Asserting party: the GCP project the organization is bound to.

            - `type: optional "gcp"`

              default: gcp

            - `project_number: string`

          - `Oidc object`

            Asserting party: a customer-registered OIDC federation issuer.

            - `type: optional "oidc"`

              default: oidc

            - `issuer: optional string or null`

              The federation issuer's URL. Null when the presented credential failed verification.

        - `ip_address: optional string or null`

        - `subject: optional string or null`

          The provider's verified identifier for the caller; its form depends on the provider.

        - `user_agent: optional string or null`

      - `AttestedDeviceActor object`

        An attested mobile device authenticated via Apple App Attest.

        - `type: optional "attested_device_actor"`

          default: attested_device_actor

        - `external_client_id: string`

        - `kid_hash: string`

        - `ip_address: optional string or null`

        - `user_agent: optional string or null`

    - `id: optional string`

      Unique identifier for the activity e.g. 'activity_abcd1234'

    - `created_at: optional string`

      When this activity occurred.

      format: date-time

    - `current_value: optional boolean or null`

      Whether the analytics API capability is enabled immediately after this change

    - `organization_id: optional string or null`

      Organization ID this activity is associated with

    - `organization_uuid: optional string or null`

      Organization UUID where the activity occurred. Null when the activity is not tied to an organization (for example, login and logout events or calls to the Compliance API).

    - `previous_value: optional boolean or null`

      Whether the analytics API capability was enabled immediately before this change

  - `OrgBanAppealSubmitted object`

    A member asked Anthropic to review a ban on the organization.

    - `type: optional "org_ban_appeal_submitted"`

      default: org_ban_appeal_submitted

    - `actor: APIActor or UserActor or UnauthenticatedUserActor or 9 more`

      - `APIActor object`

        - `type: optional "api_actor"`

          default: api_actor

        - `api_key_id: string`

        - `ip_address: string`

        - `user_agent: string`

      - `UserActor object`

        - `type: optional "user_actor"`

          default: user_actor

        - `email_address: string`

          format: email

        - `ip_address: string`

        - `user_agent: string`

        - `user_id: string`

      - `UnauthenticatedUserActor object`

        - `type: optional "unauthenticated_user_actor"`

          default: unauthenticated_user_actor

        - `ip_address: string`

        - `user_agent: string`

        - `unauthenticated_email_address: optional string or null`

          format: email

      - `AnthropicActor object`

        - `type: optional "anthropic_actor"`

          default: anthropic_actor

        - `email_address: optional string or null`

          format: email

      - `SystemActor object`

        Automated background processing performed by Anthropic systems, acting
        without a user or customer credential.

        - `type: optional "system_actor"`

          default: system_actor

        - `service: optional string or null`

          Name of the automated process that performed the action, when known.

      - `AgentActor object`

        An agent acting under its own identity rather than a user's.

        - `type: optional "agent_actor"`

          default: agent_actor

        - `agent_id: string`

          The agent's ID, such as "cagt_01HX...".

      - `AdminAPIKeyActor object`

        - `type: optional "admin_api_key_actor"`

          default: admin_api_key_actor

        - `admin_api_key_id: string`

        - `ip_address: string`

        - `user_agent: string`

      - `ServiceAccountActor object`

        - `type: optional "service_account_actor"`

          default: service_account_actor

        - `ip_address: string`

        - `service_account_id: string`

        - `user_agent: string`

      - `ScimDirectorySyncActor object`

        - `type: optional "scim_directory_sync_actor"`

          default: scim_directory_sync_actor

        - `directory_id: string`

        - `workos_event_id: string`

        - `idp_connection_type: optional string or null`

      - `FederatedIdentityActor object`

        A federated external workload authenticated via a verified OIDC token.

        Carries the verified issuer, subject, and audience claims from the
        presented JWT.

        - `type: optional "federated_identity_actor"`

          default: federated_identity_actor

        - `issuer: string`

        - `subject: string`

        - `audience: optional array of string`

        - `ip_address: optional string or null`

        - `user_agent: optional string or null`

      - `FederatedActor object`

        An external identity asserted by a trusted provider — a cloud-provider
        gateway or a customer-registered federation issuer — acting without an
        Anthropic-provisioned account or service account.

        - `type: optional "federated_actor"`

          default: federated_actor

        - `provider: Aws or Azure or Gcp or Oidc`

          - `Aws object`

            Asserting party: the AWS account the organization is bound to.

            - `type: optional "aws"`

              default: aws

            - `account_id: string`

            - `signed_principal: string`

              The AWS-signed ARN of the IAM principal that requested the token.

          - `Azure object`

            Asserting party: the Azure subscription the organization is bound to.

            - `type: optional "azure"`

              default: azure

            - `subscription_id: string`

          - `Gcp object`

            Asserting party: the GCP project the organization is bound to.

            - `type: optional "gcp"`

              default: gcp

            - `project_number: string`

          - `Oidc object`

            Asserting party: a customer-registered OIDC federation issuer.

            - `type: optional "oidc"`

              default: oidc

            - `issuer: optional string or null`

              The federation issuer's URL. Null when the presented credential failed verification.

        - `ip_address: optional string or null`

        - `subject: optional string or null`

          The provider's verified identifier for the caller; its form depends on the provider.

        - `user_agent: optional string or null`

      - `AttestedDeviceActor object`

        An attested mobile device authenticated via Apple App Attest.

        - `type: optional "attested_device_actor"`

          default: attested_device_actor

        - `external_client_id: string`

        - `kid_hash: string`

        - `ip_address: optional string or null`

        - `user_agent: optional string or null`

    - `id: optional string`

      Unique identifier for the activity e.g. 'activity_abcd1234'

    - `created_at: optional string`

      When this activity occurred.

      format: date-time

    - `organization_id: optional string or null`

      Organization ID this activity is associated with

    - `organization_uuid: optional string or null`

      Organization UUID where the activity occurred. Null when the activity is not tied to an organization (for example, login and logout events or calls to the Compliance API).

  - `OrgBulkDeleteInitiated object`

    Organization bulk deletion was initiated.

    - `type: optional "org_bulk_delete_initiated"`

      default: org_bulk_delete_initiated

    - `actor: APIActor or UserActor or UnauthenticatedUserActor or 9 more`

      - `APIActor object`

        - `type: optional "api_actor"`

          default: api_actor

        - `api_key_id: string`

        - `ip_address: string`

        - `user_agent: string`

      - `UserActor object`

        - `type: optional "user_actor"`

          default: user_actor

        - `email_address: string`

          format: email

        - `ip_address: string`

        - `user_agent: string`

        - `user_id: string`

      - `UnauthenticatedUserActor object`

        - `type: optional "unauthenticated_user_actor"`

          default: unauthenticated_user_actor

        - `ip_address: string`

        - `user_agent: string`

        - `unauthenticated_email_address: optional string or null`

          format: email

      - `AnthropicActor object`

        - `type: optional "anthropic_actor"`

          default: anthropic_actor

        - `email_address: optional string or null`

          format: email

      - `SystemActor object`

        Automated background processing performed by Anthropic systems, acting
        without a user or customer credential.

        - `type: optional "system_actor"`

          default: system_actor

        - `service: optional string or null`

          Name of the automated process that performed the action, when known.

      - `AgentActor object`

        An agent acting under its own identity rather than a user's.

        - `type: optional "agent_actor"`

          default: agent_actor

        - `agent_id: string`

          The agent's ID, such as "cagt_01HX...".

      - `AdminAPIKeyActor object`

        - `type: optional "admin_api_key_actor"`

          default: admin_api_key_actor

        - `admin_api_key_id: string`

        - `ip_address: string`

        - `user_agent: string`

      - `ServiceAccountActor object`

        - `type: optional "service_account_actor"`

          default: service_account_actor

        - `ip_address: string`

        - `service_account_id: string`

        - `user_agent: string`

      - `ScimDirectorySyncActor object`

        - `type: optional "scim_directory_sync_actor"`

          default: scim_directory_sync_actor

        - `directory_id: string`

        - `workos_event_id: string`

        - `idp_connection_type: optional string or null`

      - `FederatedIdentityActor object`

        A federated external workload authenticated via a verified OIDC token.

        Carries the verified issuer, subject, and audience claims from the
        presented JWT.

        - `type: optional "federated_identity_actor"`

          default: federated_identity_actor

        - `issuer: string`

        - `subject: string`

        - `audience: optional array of string`

        - `ip_address: optional string or null`

        - `user_agent: optional string or null`

      - `FederatedActor object`

        An external identity asserted by a trusted provider — a cloud-provider
        gateway or a customer-registered federation issuer — acting without an
        Anthropic-provisioned account or service account.

        - `type: optional "federated_actor"`

          default: federated_actor

        - `provider: Aws or Azure or Gcp or Oidc`

          - `Aws object`

            Asserting party: the AWS account the organization is bound to.

            - `type: optional "aws"`

              default: aws

            - `account_id: string`

            - `signed_principal: string`

              The AWS-signed ARN of the IAM principal that requested the token.

          - `Azure object`

            Asserting party: the Azure subscription the organization is bound to.

            - `type: optional "azure"`

              default: azure

            - `subscription_id: string`

          - `Gcp object`

            Asserting party: the GCP project the organization is bound to.

            - `type: optional "gcp"`

              default: gcp

            - `project_number: string`

          - `Oidc object`

            Asserting party: a customer-registered OIDC federation issuer.

            - `type: optional "oidc"`

              default: oidc

            - `issuer: optional string or null`

              The federation issuer's URL. Null when the presented credential failed verification.

        - `ip_address: optional string or null`

        - `subject: optional string or null`

          The provider's verified identifier for the caller; its form depends on the provider.

        - `user_agent: optional string or null`

      - `AttestedDeviceActor object`

        An attested mobile device authenticated via Apple App Attest.

        - `type: optional "attested_device_actor"`

          default: attested_device_actor

        - `external_client_id: string`

        - `kid_hash: string`

        - `ip_address: optional string or null`

        - `user_agent: optional string or null`

    - `id: optional string`

      Unique identifier for the activity e.g. 'activity_abcd1234'

    - `created_at: optional string`

      When this activity occurred.

      format: date-time

    - `organization_id: optional string or null`

      Organization ID this activity is associated with

    - `organization_uuid: optional string or null`

      Organization UUID where the activity occurred. Null when the activity is not tied to an organization (for example, login and logout events or calls to the Compliance API).

  - `OrgCapabilityGrantAdded object`

    A capability grant was added to a workspace, a role, or a cloud account linked in the Verification Portal.

    - `type: optional "org_capability_grant_added"`

      default: org_capability_grant_added

    - `actor: APIActor or UserActor or UnauthenticatedUserActor or 9 more`

      - `APIActor object`

        - `type: optional "api_actor"`

          default: api_actor

        - `api_key_id: string`

        - `ip_address: string`

        - `user_agent: string`

      - `UserActor object`

        - `type: optional "user_actor"`

          default: user_actor

        - `email_address: string`

          format: email

        - `ip_address: string`

        - `user_agent: string`

        - `user_id: string`

      - `UnauthenticatedUserActor object`

        - `type: optional "unauthenticated_user_actor"`

          default: unauthenticated_user_actor

        - `ip_address: string`

        - `user_agent: string`

        - `unauthenticated_email_address: optional string or null`

          format: email

      - `AnthropicActor object`

        - `type: optional "anthropic_actor"`

          default: anthropic_actor

        - `email_address: optional string or null`

          format: email

      - `SystemActor object`

        Automated background processing performed by Anthropic systems, acting
        without a user or customer credential.

        - `type: optional "system_actor"`

          default: system_actor

        - `service: optional string or null`

          Name of the automated process that performed the action, when known.

      - `AgentActor object`

        An agent acting under its own identity rather than a user's.

        - `type: optional "agent_actor"`

          default: agent_actor

        - `agent_id: string`

          The agent's ID, such as "cagt_01HX...".

      - `AdminAPIKeyActor object`

        - `type: optional "admin_api_key_actor"`

          default: admin_api_key_actor

        - `admin_api_key_id: string`

        - `ip_address: string`

        - `user_agent: string`

      - `ServiceAccountActor object`

        - `type: optional "service_account_actor"`

          default: service_account_actor

        - `ip_address: string`

        - `service_account_id: string`

        - `user_agent: string`

      - `ScimDirectorySyncActor object`

        - `type: optional "scim_directory_sync_actor"`

          default: scim_directory_sync_actor

        - `directory_id: string`

        - `workos_event_id: string`

        - `idp_connection_type: optional string or null`

      - `FederatedIdentityActor object`

        A federated external workload authenticated via a verified OIDC token.

        Carries the verified issuer, subject, and audience claims from the
        presented JWT.

        - `type: optional "federated_identity_actor"`

          default: federated_identity_actor

        - `issuer: string`

        - `subject: string`

        - `audience: optional array of string`

        - `ip_address: optional string or null`

        - `user_agent: optional string or null`

      - `FederatedActor object`

        An external identity asserted by a trusted provider — a cloud-provider
        gateway or a customer-registered federation issuer — acting without an
        Anthropic-provisioned account or service account.

        - `type: optional "federated_actor"`

          default: federated_actor

        - `provider: Aws or Azure or Gcp or Oidc`

          - `Aws object`

            Asserting party: the AWS account the organization is bound to.

            - `type: optional "aws"`

              default: aws

            - `account_id: string`

            - `signed_principal: string`

              The AWS-signed ARN of the IAM principal that requested the token.

          - `Azure object`

            Asserting party: the Azure subscription the organization is bound to.

            - `type: optional "azure"`

              default: azure

            - `subscription_id: string`

          - `Gcp object`

            Asserting party: the GCP project the organization is bound to.

            - `type: optional "gcp"`

              default: gcp

            - `project_number: string`

          - `Oidc object`

            Asserting party: a customer-registered OIDC federation issuer.

            - `type: optional "oidc"`

              default: oidc

            - `issuer: optional string or null`

              The federation issuer's URL. Null when the presented credential failed verification.

        - `ip_address: optional string or null`

        - `subject: optional string or null`

          The provider's verified identifier for the caller; its form depends on the provider.

        - `user_agent: optional string or null`

      - `AttestedDeviceActor object`

        An attested mobile device authenticated via Apple App Attest.

        - `type: optional "attested_device_actor"`

          default: attested_device_actor

        - `external_client_id: string`

        - `kid_hash: string`

        - `ip_address: optional string or null`

        - `user_agent: optional string or null`

    - `grant_type: string`

      The type of capability grant that was added.

    - `principal_id: string`

      The principal the grant was added to: the tagged ID of a workspace or role, an AWS account ID, or a Google Cloud project number.

    - `principal_type: "aws_account" or "google_cloud_project" or "rbac_role" or 2 more`

      The kind of principal the grant was added to (values may be added over time).

      - `"aws_account"`

      - `"google_cloud_project"`

      - `"rbac_role"`

      - `"unspecified"`

      - `"workspace"`

    - `id: optional string`

      Unique identifier for the activity e.g. 'activity_abcd1234'

    - `created_at: optional string`

      When this activity occurred.

      format: date-time

    - `organization_id: optional string or null`

      Organization ID this activity is associated with

    - `organization_uuid: optional string or null`

      Organization UUID where the activity occurred. Null when the activity is not tied to an organization (for example, login and logout events or calls to the Compliance API).

  - `OrgCapabilityGrantRemoved object`

    A capability grant was removed from a workspace, a role, or a cloud account linked in the Verification Portal.

    - `type: optional "org_capability_grant_removed"`

      default: org_capability_grant_removed

    - `actor: APIActor or UserActor or UnauthenticatedUserActor or 9 more`

      - `APIActor object`

        - `type: optional "api_actor"`

          default: api_actor

        - `api_key_id: string`

        - `ip_address: string`

        - `user_agent: string`

      - `UserActor object`

        - `type: optional "user_actor"`

          default: user_actor

        - `email_address: string`

          format: email

        - `ip_address: string`

        - `user_agent: string`

        - `user_id: string`

      - `UnauthenticatedUserActor object`

        - `type: optional "unauthenticated_user_actor"`

          default: unauthenticated_user_actor

        - `ip_address: string`

        - `user_agent: string`

        - `unauthenticated_email_address: optional string or null`

          format: email

      - `AnthropicActor object`

        - `type: optional "anthropic_actor"`

          default: anthropic_actor

        - `email_address: optional string or null`

          format: email

      - `SystemActor object`

        Automated background processing performed by Anthropic systems, acting
        without a user or customer credential.

        - `type: optional "system_actor"`

          default: system_actor

        - `service: optional string or null`

          Name of the automated process that performed the action, when known.

      - `AgentActor object`

        An agent acting under its own identity rather than a user's.

        - `type: optional "agent_actor"`

          default: agent_actor

        - `agent_id: string`

          The agent's ID, such as "cagt_01HX...".

      - `AdminAPIKeyActor object`

        - `type: optional "admin_api_key_actor"`

          default: admin_api_key_actor

        - `admin_api_key_id: string`

        - `ip_address: string`

        - `user_agent: string`

      - `ServiceAccountActor object`

        - `type: optional "service_account_actor"`

          default: service_account_actor

        - `ip_address: string`

        - `service_account_id: string`

        - `user_agent: string`

      - `ScimDirectorySyncActor object`

        - `type: optional "scim_directory_sync_actor"`

          default: scim_directory_sync_actor

        - `directory_id: string`

        - `workos_event_id: string`

        - `idp_connection_type: optional string or null`

      - `FederatedIdentityActor object`

        A federated external workload authenticated via a verified OIDC token.

        Carries the verified issuer, subject, and audience claims from the
        presented JWT.

        - `type: optional "federated_identity_actor"`

          default: federated_identity_actor

        - `issuer: string`

        - `subject: string`

        - `audience: optional array of string`

        - `ip_address: optional string or null`

        - `user_agent: optional string or null`

      - `FederatedActor object`

        An external identity asserted by a trusted provider — a cloud-provider
        gateway or a customer-registered federation issuer — acting without an
        Anthropic-provisioned account or service account.

        - `type: optional "federated_actor"`

          default: federated_actor

        - `provider: Aws or Azure or Gcp or Oidc`

          - `Aws object`

            Asserting party: the AWS account the organization is bound to.

            - `type: optional "aws"`

              default: aws

            - `account_id: string`

            - `signed_principal: string`

              The AWS-signed ARN of the IAM principal that requested the token.

          - `Azure object`

            Asserting party: the Azure subscription the organization is bound to.

            - `type: optional "azure"`

              default: azure

            - `subscription_id: string`

          - `Gcp object`

            Asserting party: the GCP project the organization is bound to.

            - `type: optional "gcp"`

              default: gcp

            - `project_number: string`

          - `Oidc object`

            Asserting party: a customer-registered OIDC federation issuer.

            - `type: optional "oidc"`

              default: oidc

            - `issuer: optional string or null`

              The federation issuer's URL. Null when the presented credential failed verification.

        - `ip_address: optional string or null`

        - `subject: optional string or null`

          The provider's verified identifier for the caller; its form depends on the provider.

        - `user_agent: optional string or null`

      - `AttestedDeviceActor object`

        An attested mobile device authenticated via Apple App Attest.

        - `type: optional "attested_device_actor"`

          default: attested_device_actor

        - `external_client_id: string`

        - `kid_hash: string`

        - `ip_address: optional string or null`

        - `user_agent: optional string or null`

    - `grant_type: string`

      The type of capability grant that was removed.

    - `principal_id: string`

      The principal the grant was removed from: the tagged ID of a workspace or role, an AWS account ID, or a Google Cloud project number.

    - `principal_type: "aws_account" or "google_cloud_project" or "rbac_role" or 2 more`

      The kind of principal the grant was removed from (values may be added over time).

      - `"aws_account"`

      - `"google_cloud_project"`

      - `"rbac_role"`

      - `"unspecified"`

      - `"workspace"`

    - `id: optional string`

      Unique identifier for the activity e.g. 'activity_abcd1234'

    - `created_at: optional string`

      When this activity occurred.

      format: date-time

    - `organization_id: optional string or null`

      Organization ID this activity is associated with

    - `organization_uuid: optional string or null`

      Organization UUID where the activity occurred. Null when the activity is not tied to an organization (for example, login and logout events or calls to the Compliance API).

  - `OrgChatCoworkUnifiedDisabled object`

    The organization's setting for the unified Chat and Cowork experience was turned off.

    - `type: optional "org_chat_cowork_unified_disabled"`

      default: org_chat_cowork_unified_disabled

    - `actor: APIActor or UserActor or UnauthenticatedUserActor or 9 more`

      - `APIActor object`

        - `type: optional "api_actor"`

          default: api_actor

        - `api_key_id: string`

        - `ip_address: string`

        - `user_agent: string`

      - `UserActor object`

        - `type: optional "user_actor"`

          default: user_actor

        - `email_address: string`

          format: email

        - `ip_address: string`

        - `user_agent: string`

        - `user_id: string`

      - `UnauthenticatedUserActor object`

        - `type: optional "unauthenticated_user_actor"`

          default: unauthenticated_user_actor

        - `ip_address: string`

        - `user_agent: string`

        - `unauthenticated_email_address: optional string or null`

          format: email

      - `AnthropicActor object`

        - `type: optional "anthropic_actor"`

          default: anthropic_actor

        - `email_address: optional string or null`

          format: email

      - `SystemActor object`

        Automated background processing performed by Anthropic systems, acting
        without a user or customer credential.

        - `type: optional "system_actor"`

          default: system_actor

        - `service: optional string or null`

          Name of the automated process that performed the action, when known.

      - `AgentActor object`

        An agent acting under its own identity rather than a user's.

        - `type: optional "agent_actor"`

          default: agent_actor

        - `agent_id: string`

          The agent's ID, such as "cagt_01HX...".

      - `AdminAPIKeyActor object`

        - `type: optional "admin_api_key_actor"`

          default: admin_api_key_actor

        - `admin_api_key_id: string`

        - `ip_address: string`

        - `user_agent: string`

      - `ServiceAccountActor object`

        - `type: optional "service_account_actor"`

          default: service_account_actor

        - `ip_address: string`

        - `service_account_id: string`

        - `user_agent: string`

      - `ScimDirectorySyncActor object`

        - `type: optional "scim_directory_sync_actor"`

          default: scim_directory_sync_actor

        - `directory_id: string`

        - `workos_event_id: string`

        - `idp_connection_type: optional string or null`

      - `FederatedIdentityActor object`

        A federated external workload authenticated via a verified OIDC token.

        Carries the verified issuer, subject, and audience claims from the
        presented JWT.

        - `type: optional "federated_identity_actor"`

          default: federated_identity_actor

        - `issuer: string`

        - `subject: string`

        - `audience: optional array of string`

        - `ip_address: optional string or null`

        - `user_agent: optional string or null`

      - `FederatedActor object`

        An external identity asserted by a trusted provider — a cloud-provider
        gateway or a customer-registered federation issuer — acting without an
        Anthropic-provisioned account or service account.

        - `type: optional "federated_actor"`

          default: federated_actor

        - `provider: Aws or Azure or Gcp or Oidc`

          - `Aws object`

            Asserting party: the AWS account the organization is bound to.

            - `type: optional "aws"`

              default: aws

            - `account_id: string`

            - `signed_principal: string`

              The AWS-signed ARN of the IAM principal that requested the token.

          - `Azure object`

            Asserting party: the Azure subscription the organization is bound to.

            - `type: optional "azure"`

              default: azure

            - `subscription_id: string`

          - `Gcp object`

            Asserting party: the GCP project the organization is bound to.

            - `type: optional "gcp"`

              default: gcp

            - `project_number: string`

          - `Oidc object`

            Asserting party: a customer-registered OIDC federation issuer.

            - `type: optional "oidc"`

              default: oidc

            - `issuer: optional string or null`

              The federation issuer's URL. Null when the presented credential failed verification.

        - `ip_address: optional string or null`

        - `subject: optional string or null`

          The provider's verified identifier for the caller; its form depends on the provider.

        - `user_agent: optional string or null`

      - `AttestedDeviceActor object`

        An attested mobile device authenticated via Apple App Attest.

        - `type: optional "attested_device_actor"`

          default: attested_device_actor

        - `external_client_id: string`

        - `kid_hash: string`

        - `ip_address: optional string or null`

        - `user_agent: optional string or null`

    - `id: optional string`

      Unique identifier for the activity e.g. 'activity_abcd1234'

    - `created_at: optional string`

      When this activity occurred.

      format: date-time

    - `current_value: optional boolean or null`

      Setting value immediately after this change

    - `organization_id: optional string or null`

      Organization ID this activity is associated with

    - `organization_uuid: optional string or null`

      Organization UUID where the activity occurred. Null when the activity is not tied to an organization (for example, login and logout events or calls to the Compliance API).

    - `previous_value: optional boolean or null`

      Setting value immediately before this change

  - `OrgChatCoworkUnifiedEnabled object`

    The organization's setting for the unified Chat and Cowork experience was turned on.

    - `type: optional "org_chat_cowork_unified_enabled"`

      default: org_chat_cowork_unified_enabled

    - `actor: APIActor or UserActor or UnauthenticatedUserActor or 9 more`

      - `APIActor object`

        - `type: optional "api_actor"`

          default: api_actor

        - `api_key_id: string`

        - `ip_address: string`

        - `user_agent: string`

      - `UserActor object`

        - `type: optional "user_actor"`

          default: user_actor

        - `email_address: string`

          format: email

        - `ip_address: string`

        - `user_agent: string`

        - `user_id: string`

      - `UnauthenticatedUserActor object`

        - `type: optional "unauthenticated_user_actor"`

          default: unauthenticated_user_actor

        - `ip_address: string`

        - `user_agent: string`

        - `unauthenticated_email_address: optional string or null`

          format: email

      - `AnthropicActor object`

        - `type: optional "anthropic_actor"`

          default: anthropic_actor

        - `email_address: optional string or null`

          format: email

      - `SystemActor object`

        Automated background processing performed by Anthropic systems, acting
        without a user or customer credential.

        - `type: optional "system_actor"`

          default: system_actor

        - `service: optional string or null`

          Name of the automated process that performed the action, when known.

      - `AgentActor object`

        An agent acting under its own identity rather than a user's.

        - `type: optional "agent_actor"`

          default: agent_actor

        - `agent_id: string`

          The agent's ID, such as "cagt_01HX...".

      - `AdminAPIKeyActor object`

        - `type: optional "admin_api_key_actor"`

          default: admin_api_key_actor

        - `admin_api_key_id: string`

        - `ip_address: string`

        - `user_agent: string`

      - `ServiceAccountActor object`

        - `type: optional "service_account_actor"`

          default: service_account_actor

        - `ip_address: string`

        - `service_account_id: string`

        - `user_agent: string`

      - `ScimDirectorySyncActor object`

        - `type: optional "scim_directory_sync_actor"`

          default: scim_directory_sync_actor

        - `directory_id: string`

        - `workos_event_id: string`

        - `idp_connection_type: optional string or null`

      - `FederatedIdentityActor object`

        A federated external workload authenticated via a verified OIDC token.

        Carries the verified issuer, subject, and audience claims from the
        presented JWT.

        - `type: optional "federated_identity_actor"`

          default: federated_identity_actor

        - `issuer: string`

        - `subject: string`

        - `audience: optional array of string`

        - `ip_address: optional string or null`

        - `user_agent: optional string or null`

      - `FederatedActor object`

        An external identity asserted by a trusted provider — a cloud-provider
        gateway or a customer-registered federation issuer — acting without an
        Anthropic-provisioned account or service account.

        - `type: optional "federated_actor"`

          default: federated_actor

        - `provider: Aws or Azure or Gcp or Oidc`

          - `Aws object`

            Asserting party: the AWS account the organization is bound to.

            - `type: optional "aws"`

              default: aws

            - `account_id: string`

            - `signed_principal: string`

              The AWS-signed ARN of the IAM principal that requested the token.

          - `Azure object`

            Asserting party: the Azure subscription the organization is bound to.

            - `type: optional "azure"`

              default: azure

            - `subscription_id: string`

          - `Gcp object`

            Asserting party: the GCP project the organization is bound to.

            - `type: optional "gcp"`

              default: gcp

            - `project_number: string`

          - `Oidc object`

            Asserting party: a customer-registered OIDC federation issuer.

            - `type: optional "oidc"`

              default: oidc

            - `issuer: optional string or null`

              The federation issuer's URL. Null when the presented credential failed verification.

        - `ip_address: optional string or null`

        - `subject: optional string or null`

          The provider's verified identifier for the caller; its form depends on the provider.

        - `user_agent: optional string or null`

      - `AttestedDeviceActor object`

        An attested mobile device authenticated via Apple App Attest.

        - `type: optional "attested_device_actor"`

          default: attested_device_actor

        - `external_client_id: string`

        - `kid_hash: string`

        - `ip_address: optional string or null`

        - `user_agent: optional string or null`

    - `id: optional string`

      Unique identifier for the activity e.g. 'activity_abcd1234'

    - `created_at: optional string`

      When this activity occurred.

      format: date-time

    - `current_value: optional boolean or null`

      Setting value immediately after this change

    - `organization_id: optional string or null`

      Organization ID this activity is associated with

    - `organization_uuid: optional string or null`

      Organization UUID where the activity occurred. Null when the activity is not tied to an organization (for example, login and logout events or calls to the Compliance API).

    - `previous_value: optional boolean or null`

      Setting value immediately before this change

  - `OrgClaudeCodeDataSharingDisabled object`

    Organization Claude Code data sharing was disabled.

    - `type: optional "org_claude_code_data_sharing_disabled"`

      default: org_claude_code_data_sharing_disabled

    - `actor: APIActor or UserActor or UnauthenticatedUserActor or 9 more`

      - `APIActor object`

        - `type: optional "api_actor"`

          default: api_actor

        - `api_key_id: string`

        - `ip_address: string`

        - `user_agent: string`

      - `UserActor object`

        - `type: optional "user_actor"`

          default: user_actor

        - `email_address: string`

          format: email

        - `ip_address: string`

        - `user_agent: string`

        - `user_id: string`

      - `UnauthenticatedUserActor object`

        - `type: optional "unauthenticated_user_actor"`

          default: unauthenticated_user_actor

        - `ip_address: string`

        - `user_agent: string`

        - `unauthenticated_email_address: optional string or null`

          format: email

      - `AnthropicActor object`

        - `type: optional "anthropic_actor"`

          default: anthropic_actor

        - `email_address: optional string or null`

          format: email

      - `SystemActor object`

        Automated background processing performed by Anthropic systems, acting
        without a user or customer credential.

        - `type: optional "system_actor"`

          default: system_actor

        - `service: optional string or null`

          Name of the automated process that performed the action, when known.

      - `AgentActor object`

        An agent acting under its own identity rather than a user's.

        - `type: optional "agent_actor"`

          default: agent_actor

        - `agent_id: string`

          The agent's ID, such as "cagt_01HX...".

      - `AdminAPIKeyActor object`

        - `type: optional "admin_api_key_actor"`

          default: admin_api_key_actor

        - `admin_api_key_id: string`

        - `ip_address: string`

        - `user_agent: string`

      - `ServiceAccountActor object`

        - `type: optional "service_account_actor"`

          default: service_account_actor

        - `ip_address: string`

        - `service_account_id: string`

        - `user_agent: string`

      - `ScimDirectorySyncActor object`

        - `type: optional "scim_directory_sync_actor"`

          default: scim_directory_sync_actor

        - `directory_id: string`

        - `workos_event_id: string`

        - `idp_connection_type: optional string or null`

      - `FederatedIdentityActor object`

        A federated external workload authenticated via a verified OIDC token.

        Carries the verified issuer, subject, and audience claims from the
        presented JWT.

        - `type: optional "federated_identity_actor"`

          default: federated_identity_actor

        - `issuer: string`

        - `subject: string`

        - `audience: optional array of string`

        - `ip_address: optional string or null`

        - `user_agent: optional string or null`

      - `FederatedActor object`

        An external identity asserted by a trusted provider — a cloud-provider
        gateway or a customer-registered federation issuer — acting without an
        Anthropic-provisioned account or service account.

        - `type: optional "federated_actor"`

          default: federated_actor

        - `provider: Aws or Azure or Gcp or Oidc`

          - `Aws object`

            Asserting party: the AWS account the organization is bound to.

            - `type: optional "aws"`

              default: aws

            - `account_id: string`

            - `signed_principal: string`

              The AWS-signed ARN of the IAM principal that requested the token.

          - `Azure object`

            Asserting party: the Azure subscription the organization is bound to.

            - `type: optional "azure"`

              default: azure

            - `subscription_id: string`

          - `Gcp object`

            Asserting party: the GCP project the organization is bound to.

            - `type: optional "gcp"`

              default: gcp

            - `project_number: string`

          - `Oidc object`

            Asserting party: a customer-registered OIDC federation issuer.

            - `type: optional "oidc"`

              default: oidc

            - `issuer: optional string or null`

              The federation issuer's URL. Null when the presented credential failed verification.

        - `ip_address: optional string or null`

        - `subject: optional string or null`

          The provider's verified identifier for the caller; its form depends on the provider.

        - `user_agent: optional string or null`

      - `AttestedDeviceActor object`

        An attested mobile device authenticated via Apple App Attest.

        - `type: optional "attested_device_actor"`

          default: attested_device_actor

        - `external_client_id: string`

        - `kid_hash: string`

        - `ip_address: optional string or null`

        - `user_agent: optional string or null`

    - `id: optional string`

      Unique identifier for the activity e.g. 'activity_abcd1234'

    - `created_at: optional string`

      When this activity occurred.

      format: date-time

    - `current_value: optional boolean or null`

      Setting value immediately after this change

    - `organization_id: optional string or null`

      Organization ID this activity is associated with

    - `organization_uuid: optional string or null`

      Organization UUID where the activity occurred. Null when the activity is not tied to an organization (for example, login and logout events or calls to the Compliance API).

    - `previous_value: optional boolean or null`

      Setting value immediately before this change

  - `OrgClaudeCodeDataSharingEnabled object`

    Organization Claude Code data sharing was enabled.

    - `type: optional "org_claude_code_data_sharing_enabled"`

      default: org_claude_code_data_sharing_enabled

    - `actor: APIActor or UserActor or UnauthenticatedUserActor or 9 more`

      - `APIActor object`

        - `type: optional "api_actor"`

          default: api_actor

        - `api_key_id: string`

        - `ip_address: string`

        - `user_agent: string`

      - `UserActor object`

        - `type: optional "user_actor"`

          default: user_actor

        - `email_address: string`

          format: email

        - `ip_address: string`

        - `user_agent: string`

        - `user_id: string`

      - `UnauthenticatedUserActor object`

        - `type: optional "unauthenticated_user_actor"`

          default: unauthenticated_user_actor

        - `ip_address: string`

        - `user_agent: string`

        - `unauthenticated_email_address: optional string or null`

          format: email

      - `AnthropicActor object`

        - `type: optional "anthropic_actor"`

          default: anthropic_actor

        - `email_address: optional string or null`

          format: email

      - `SystemActor object`

        Automated background processing performed by Anthropic systems, acting
        without a user or customer credential.

        - `type: optional "system_actor"`

          default: system_actor

        - `service: optional string or null`

          Name of the automated process that performed the action, when known.

      - `AgentActor object`

        An agent acting under its own identity rather than a user's.

        - `type: optional "agent_actor"`

          default: agent_actor

        - `agent_id: string`

          The agent's ID, such as "cagt_01HX...".

      - `AdminAPIKeyActor object`

        - `type: optional "admin_api_key_actor"`

          default: admin_api_key_actor

        - `admin_api_key_id: string`

        - `ip_address: string`

        - `user_agent: string`

      - `ServiceAccountActor object`

        - `type: optional "service_account_actor"`

          default: service_account_actor

        - `ip_address: string`

        - `service_account_id: string`

        - `user_agent: string`

      - `ScimDirectorySyncActor object`

        - `type: optional "scim_directory_sync_actor"`

          default: scim_directory_sync_actor

        - `directory_id: string`

        - `workos_event_id: string`

        - `idp_connection_type: optional string or null`

      - `FederatedIdentityActor object`

        A federated external workload authenticated via a verified OIDC token.

        Carries the verified issuer, subject, and audience claims from the
        presented JWT.

        - `type: optional "federated_identity_actor"`

          default: federated_identity_actor

        - `issuer: string`

        - `subject: string`

        - `audience: optional array of string`

        - `ip_address: optional string or null`

        - `user_agent: optional string or null`

      - `FederatedActor object`

        An external identity asserted by a trusted provider — a cloud-provider
        gateway or a customer-registered federation issuer — acting without an
        Anthropic-provisioned account or service account.

        - `type: optional "federated_actor"`

          default: federated_actor

        - `provider: Aws or Azure or Gcp or Oidc`

          - `Aws object`

            Asserting party: the AWS account the organization is bound to.

            - `type: optional "aws"`

              default: aws

            - `account_id: string`

            - `signed_principal: string`

              The AWS-signed ARN of the IAM principal that requested the token.

          - `Azure object`

            Asserting party: the Azure subscription the organization is bound to.

            - `type: optional "azure"`

              default: azure

            - `subscription_id: string`

          - `Gcp object`

            Asserting party: the GCP project the organization is bound to.

            - `type: optional "gcp"`

              default: gcp

            - `project_number: string`

          - `Oidc object`

            Asserting party: a customer-registered OIDC federation issuer.

            - `type: optional "oidc"`

              default: oidc

            - `issuer: optional string or null`

              The federation issuer's URL. Null when the presented credential failed verification.

        - `ip_address: optional string or null`

        - `subject: optional string or null`

          The provider's verified identifier for the caller; its form depends on the provider.

        - `user_agent: optional string or null`

      - `AttestedDeviceActor object`

        An attested mobile device authenticated via Apple App Attest.

        - `type: optional "attested_device_actor"`

          default: attested_device_actor

        - `external_client_id: string`

        - `kid_hash: string`

        - `ip_address: optional string or null`

        - `user_agent: optional string or null`

    - `id: optional string`

      Unique identifier for the activity e.g. 'activity_abcd1234'

    - `created_at: optional string`

      When this activity occurred.

      format: date-time

    - `current_value: optional boolean or null`

      Setting value immediately after this change

    - `organization_id: optional string or null`

      Organization ID this activity is associated with

    - `organization_uuid: optional string or null`

      Organization UUID where the activity occurred. Null when the activity is not tied to an organization (for example, login and logout events or calls to the Compliance API).

    - `previous_value: optional boolean or null`

      Setting value immediately before this change

  - `OrgClaudeCodeDesktopDisabled object`

    Organization Claude Code Desktop was disabled.

    - `type: optional "org_claude_code_desktop_disabled"`

      default: org_claude_code_desktop_disabled

    - `actor: APIActor or UserActor or UnauthenticatedUserActor or 9 more`

      - `APIActor object`

        - `type: optional "api_actor"`

          default: api_actor

        - `api_key_id: string`

        - `ip_address: string`

        - `user_agent: string`

      - `UserActor object`

        - `type: optional "user_actor"`

          default: user_actor

        - `email_address: string`

          format: email

        - `ip_address: string`

        - `user_agent: string`

        - `user_id: string`

      - `UnauthenticatedUserActor object`

        - `type: optional "unauthenticated_user_actor"`

          default: unauthenticated_user_actor

        - `ip_address: string`

        - `user_agent: string`

        - `unauthenticated_email_address: optional string or null`

          format: email

      - `AnthropicActor object`

        - `type: optional "anthropic_actor"`

          default: anthropic_actor

        - `email_address: optional string or null`

          format: email

      - `SystemActor object`

        Automated background processing performed by Anthropic systems, acting
        without a user or customer credential.

        - `type: optional "system_actor"`

          default: system_actor

        - `service: optional string or null`

          Name of the automated process that performed the action, when known.

      - `AgentActor object`

        An agent acting under its own identity rather than a user's.

        - `type: optional "agent_actor"`

          default: agent_actor

        - `agent_id: string`

          The agent's ID, such as "cagt_01HX...".

      - `AdminAPIKeyActor object`

        - `type: optional "admin_api_key_actor"`

          default: admin_api_key_actor

        - `admin_api_key_id: string`

        - `ip_address: string`

        - `user_agent: string`

      - `ServiceAccountActor object`

        - `type: optional "service_account_actor"`

          default: service_account_actor

        - `ip_address: string`

        - `service_account_id: string`

        - `user_agent: string`

      - `ScimDirectorySyncActor object`

        - `type: optional "scim_directory_sync_actor"`

          default: scim_directory_sync_actor

        - `directory_id: string`

        - `workos_event_id: string`

        - `idp_connection_type: optional string or null`

      - `FederatedIdentityActor object`

        A federated external workload authenticated via a verified OIDC token.

        Carries the verified issuer, subject, and audience claims from the
        presented JWT.

        - `type: optional "federated_identity_actor"`

          default: federated_identity_actor

        - `issuer: string`

        - `subject: string`

        - `audience: optional array of string`

        - `ip_address: optional string or null`

        - `user_agent: optional string or null`

      - `FederatedActor object`

        An external identity asserted by a trusted provider — a cloud-provider
        gateway or a customer-registered federation issuer — acting without an
        Anthropic-provisioned account or service account.

        - `type: optional "federated_actor"`

          default: federated_actor

        - `provider: Aws or Azure or Gcp or Oidc`

          - `Aws object`

            Asserting party: the AWS account the organization is bound to.

            - `type: optional "aws"`

              default: aws

            - `account_id: string`

            - `signed_principal: string`

              The AWS-signed ARN of the IAM principal that requested the token.

          - `Azure object`

            Asserting party: the Azure subscription the organization is bound to.

            - `type: optional "azure"`

              default: azure

            - `subscription_id: string`

          - `Gcp object`

            Asserting party: the GCP project the organization is bound to.

            - `type: optional "gcp"`

              default: gcp

            - `project_number: string`

          - `Oidc object`

            Asserting party: a customer-registered OIDC federation issuer.

            - `type: optional "oidc"`

              default: oidc

            - `issuer: optional string or null`

              The federation issuer's URL. Null when the presented credential failed verification.

        - `ip_address: optional string or null`

        - `subject: optional string or null`

          The provider's verified identifier for the caller; its form depends on the provider.

        - `user_agent: optional string or null`

      - `AttestedDeviceActor object`

        An attested mobile device authenticated via Apple App Attest.

        - `type: optional "attested_device_actor"`

          default: attested_device_actor

        - `external_client_id: string`

        - `kid_hash: string`

        - `ip_address: optional string or null`

        - `user_agent: optional string or null`

    - `id: optional string`

      Unique identifier for the activity e.g. 'activity_abcd1234'

    - `created_at: optional string`

      When this activity occurred.

      format: date-time

    - `current_value: optional boolean or null`

      Setting value immediately after this change

    - `organization_id: optional string or null`

      Organization ID this activity is associated with

    - `organization_uuid: optional string or null`

      Organization UUID where the activity occurred. Null when the activity is not tied to an organization (for example, login and logout events or calls to the Compliance API).

    - `previous_value: optional boolean or null`

      Setting value immediately before this change

  - `OrgClaudeCodeDesktopEnabled object`

    Organization Claude Code Desktop was enabled.

    - `type: optional "org_claude_code_desktop_enabled"`

      default: org_claude_code_desktop_enabled

    - `actor: APIActor or UserActor or UnauthenticatedUserActor or 9 more`

      - `APIActor object`

        - `type: optional "api_actor"`

          default: api_actor

        - `api_key_id: string`

        - `ip_address: string`

        - `user_agent: string`

      - `UserActor object`

        - `type: optional "user_actor"`

          default: user_actor

        - `email_address: string`

          format: email

        - `ip_address: string`

        - `user_agent: string`

        - `user_id: string`

      - `UnauthenticatedUserActor object`

        - `type: optional "unauthenticated_user_actor"`

          default: unauthenticated_user_actor

        - `ip_address: string`

        - `user_agent: string`

        - `unauthenticated_email_address: optional string or null`

          format: email

      - `AnthropicActor object`

        - `type: optional "anthropic_actor"`

          default: anthropic_actor

        - `email_address: optional string or null`

          format: email

      - `SystemActor object`

        Automated background processing performed by Anthropic systems, acting
        without a user or customer credential.

        - `type: optional "system_actor"`

          default: system_actor

        - `service: optional string or null`

          Name of the automated process that performed the action, when known.

      - `AgentActor object`

        An agent acting under its own identity rather than a user's.

        - `type: optional "agent_actor"`

          default: agent_actor

        - `agent_id: string`

          The agent's ID, such as "cagt_01HX...".

      - `AdminAPIKeyActor object`

        - `type: optional "admin_api_key_actor"`

          default: admin_api_key_actor

        - `admin_api_key_id: string`

        - `ip_address: string`

        - `user_agent: string`

      - `ServiceAccountActor object`

        - `type: optional "service_account_actor"`

          default: service_account_actor

        - `ip_address: string`

        - `service_account_id: string`

        - `user_agent: string`

      - `ScimDirectorySyncActor object`

        - `type: optional "scim_directory_sync_actor"`

          default: scim_directory_sync_actor

        - `directory_id: string`

        - `workos_event_id: string`

        - `idp_connection_type: optional string or null`

      - `FederatedIdentityActor object`

        A federated external workload authenticated via a verified OIDC token.

        Carries the verified issuer, subject, and audience claims from the
        presented JWT.

        - `type: optional "federated_identity_actor"`

          default: federated_identity_actor

        - `issuer: string`

        - `subject: string`

        - `audience: optional array of string`

        - `ip_address: optional string or null`

        - `user_agent: optional string or null`

      - `FederatedActor object`

        An external identity asserted by a trusted provider — a cloud-provider
        gateway or a customer-registered federation issuer — acting without an
        Anthropic-provisioned account or service account.

        - `type: optional "federated_actor"`

          default: federated_actor

        - `provider: Aws or Azure or Gcp or Oidc`

          - `Aws object`

            Asserting party: the AWS account the organization is bound to.

            - `type: optional "aws"`

              default: aws

            - `account_id: string`

            - `signed_principal: string`

              The AWS-signed ARN of the IAM principal that requested the token.

          - `Azure object`

            Asserting party: the Azure subscription the organization is bound to.

            - `type: optional "azure"`

              default: azure

            - `subscription_id: string`

          - `Gcp object`

            Asserting party: the GCP project the organization is bound to.

            - `type: optional "gcp"`

              default: gcp

            - `project_number: string`

          - `Oidc object`

            Asserting party: a customer-registered OIDC federation issuer.

            - `type: optional "oidc"`

              default: oidc

            - `issuer: optional string or null`

              The federation issuer's URL. Null when the presented credential failed verification.

        - `ip_address: optional string or null`

        - `subject: optional string or null`

          The provider's verified identifier for the caller; its form depends on the provider.

        - `user_agent: optional string or null`

      - `AttestedDeviceActor object`

        An attested mobile device authenticated via Apple App Attest.

        - `type: optional "attested_device_actor"`

          default: attested_device_actor

        - `external_client_id: string`

        - `kid_hash: string`

        - `ip_address: optional string or null`

        - `user_agent: optional string or null`

    - `id: optional string`

      Unique identifier for the activity e.g. 'activity_abcd1234'

    - `created_at: optional string`

      When this activity occurred.

      format: date-time

    - `current_value: optional boolean or null`

      Setting value immediately after this change

    - `organization_id: optional string or null`

      Organization ID this activity is associated with

    - `organization_uuid: optional string or null`

      Organization UUID where the activity occurred. Null when the activity is not tied to an organization (for example, login and logout events or calls to the Compliance API).

    - `previous_value: optional boolean or null`

      Setting value immediately before this change

  - `OrgClaudeCodeManagedSettingsAssignmentDeactivated object`

    A group with an assigned Claude Code managed-settings profile was deleted, so the profile no longer applies through that group.

    - `type: optional "org_claude_code_managed_settings_assignment_deactivated"`

      default: org_claude_code_managed_settings_assignment_deactivated

    - `actor: APIActor or UserActor or UnauthenticatedUserActor or 9 more`

      - `APIActor object`

        - `type: optional "api_actor"`

          default: api_actor

        - `api_key_id: string`

        - `ip_address: string`

        - `user_agent: string`

      - `UserActor object`

        - `type: optional "user_actor"`

          default: user_actor

        - `email_address: string`

          format: email

        - `ip_address: string`

        - `user_agent: string`

        - `user_id: string`

      - `UnauthenticatedUserActor object`

        - `type: optional "unauthenticated_user_actor"`

          default: unauthenticated_user_actor

        - `ip_address: string`

        - `user_agent: string`

        - `unauthenticated_email_address: optional string or null`

          format: email

      - `AnthropicActor object`

        - `type: optional "anthropic_actor"`

          default: anthropic_actor

        - `email_address: optional string or null`

          format: email

      - `SystemActor object`

        Automated background processing performed by Anthropic systems, acting
        without a user or customer credential.

        - `type: optional "system_actor"`

          default: system_actor

        - `service: optional string or null`

          Name of the automated process that performed the action, when known.

      - `AgentActor object`

        An agent acting under its own identity rather than a user's.

        - `type: optional "agent_actor"`

          default: agent_actor

        - `agent_id: string`

          The agent's ID, such as "cagt_01HX...".

      - `AdminAPIKeyActor object`

        - `type: optional "admin_api_key_actor"`

          default: admin_api_key_actor

        - `admin_api_key_id: string`

        - `ip_address: string`

        - `user_agent: string`

      - `ServiceAccountActor object`

        - `type: optional "service_account_actor"`

          default: service_account_actor

        - `ip_address: string`

        - `service_account_id: string`

        - `user_agent: string`

      - `ScimDirectorySyncActor object`

        - `type: optional "scim_directory_sync_actor"`

          default: scim_directory_sync_actor

        - `directory_id: string`

        - `workos_event_id: string`

        - `idp_connection_type: optional string or null`

      - `FederatedIdentityActor object`

        A federated external workload authenticated via a verified OIDC token.

        Carries the verified issuer, subject, and audience claims from the
        presented JWT.

        - `type: optional "federated_identity_actor"`

          default: federated_identity_actor

        - `issuer: string`

        - `subject: string`

        - `audience: optional array of string`

        - `ip_address: optional string or null`

        - `user_agent: optional string or null`

      - `FederatedActor object`

        An external identity asserted by a trusted provider — a cloud-provider
        gateway or a customer-registered federation issuer — acting without an
        Anthropic-provisioned account or service account.

        - `type: optional "federated_actor"`

          default: federated_actor

        - `provider: Aws or Azure or Gcp or Oidc`

          - `Aws object`

            Asserting party: the AWS account the organization is bound to.

            - `type: optional "aws"`

              default: aws

            - `account_id: string`

            - `signed_principal: string`

              The AWS-signed ARN of the IAM principal that requested the token.

          - `Azure object`

            Asserting party: the Azure subscription the organization is bound to.

            - `type: optional "azure"`

              default: azure

            - `subscription_id: string`

          - `Gcp object`

            Asserting party: the GCP project the organization is bound to.

            - `type: optional "gcp"`

              default: gcp

            - `project_number: string`

          - `Oidc object`

            Asserting party: a customer-registered OIDC federation issuer.

            - `type: optional "oidc"`

              default: oidc

            - `issuer: optional string or null`

              The federation issuer's URL. Null when the presented credential failed verification.

        - `ip_address: optional string or null`

        - `subject: optional string or null`

          The provider's verified identifier for the caller; its form depends on the provider.

        - `user_agent: optional string or null`

      - `AttestedDeviceActor object`

        An attested mobile device authenticated via Apple App Attest.

        - `type: optional "attested_device_actor"`

          default: attested_device_actor

        - `external_client_id: string`

        - `kid_hash: string`

        - `ip_address: optional string or null`

        - `user_agent: optional string or null`

    - `group_id: string`

      Tagged ID (rbac_group_...) of the deleted group.

    - `profile_id: string`

      Tagged ID (cmsp_...) of the profile that was assigned to the group.

    - `id: optional string`

      Unique identifier for the activity e.g. 'activity_abcd1234'

    - `created_at: optional string`

      When this activity occurred.

      format: date-time

    - `organization_id: optional string or null`

      Organization ID this activity is associated with

    - `organization_uuid: optional string or null`

      Organization UUID where the activity occurred. Null when the activity is not tied to an organization (for example, login and logout events or calls to the Compliance API).

    - `rank: optional number or null`

      The group's place in the ranked list of assignments, where 0 is first.

  - `OrgClaudeCodeManagedSettingsAssignmentsUpdated object`

    The organization's Claude Code group-based managed-settings assignment list was replaced: the ranked mapping of user groups to settings profiles, and the optional catch-all profile for users in no listed group.

    - `type: optional "org_claude_code_managed_settings_assignments_updated"`

      default: org_claude_code_managed_settings_assignments_updated

    - `actor: APIActor or UserActor or UnauthenticatedUserActor or 9 more`

      - `APIActor object`

        - `type: optional "api_actor"`

          default: api_actor

        - `api_key_id: string`

        - `ip_address: string`

        - `user_agent: string`

      - `UserActor object`

        - `type: optional "user_actor"`

          default: user_actor

        - `email_address: string`

          format: email

        - `ip_address: string`

        - `user_agent: string`

        - `user_id: string`

      - `UnauthenticatedUserActor object`

        - `type: optional "unauthenticated_user_actor"`

          default: unauthenticated_user_actor

        - `ip_address: string`

        - `user_agent: string`

        - `unauthenticated_email_address: optional string or null`

          format: email

      - `AnthropicActor object`

        - `type: optional "anthropic_actor"`

          default: anthropic_actor

        - `email_address: optional string or null`

          format: email

      - `SystemActor object`

        Automated background processing performed by Anthropic systems, acting
        without a user or customer credential.

        - `type: optional "system_actor"`

          default: system_actor

        - `service: optional string or null`

          Name of the automated process that performed the action, when known.

      - `AgentActor object`

        An agent acting under its own identity rather than a user's.

        - `type: optional "agent_actor"`

          default: agent_actor

        - `agent_id: string`

          The agent's ID, such as "cagt_01HX...".

      - `AdminAPIKeyActor object`

        - `type: optional "admin_api_key_actor"`

          default: admin_api_key_actor

        - `admin_api_key_id: string`

        - `ip_address: string`

        - `user_agent: string`

      - `ServiceAccountActor object`

        - `type: optional "service_account_actor"`

          default: service_account_actor

        - `ip_address: string`

        - `service_account_id: string`

        - `user_agent: string`

      - `ScimDirectorySyncActor object`

        - `type: optional "scim_directory_sync_actor"`

          default: scim_directory_sync_actor

        - `directory_id: string`

        - `workos_event_id: string`

        - `idp_connection_type: optional string or null`

      - `FederatedIdentityActor object`

        A federated external workload authenticated via a verified OIDC token.

        Carries the verified issuer, subject, and audience claims from the
        presented JWT.

        - `type: optional "federated_identity_actor"`

          default: federated_identity_actor

        - `issuer: string`

        - `subject: string`

        - `audience: optional array of string`

        - `ip_address: optional string or null`

        - `user_agent: optional string or null`

      - `FederatedActor object`

        An external identity asserted by a trusted provider — a cloud-provider
        gateway or a customer-registered federation issuer — acting without an
        Anthropic-provisioned account or service account.

        - `type: optional "federated_actor"`

          default: federated_actor

        - `provider: Aws or Azure or Gcp or Oidc`

          - `Aws object`

            Asserting party: the AWS account the organization is bound to.

            - `type: optional "aws"`

              default: aws

            - `account_id: string`

            - `signed_principal: string`

              The AWS-signed ARN of the IAM principal that requested the token.

          - `Azure object`

            Asserting party: the Azure subscription the organization is bound to.

            - `type: optional "azure"`

              default: azure

            - `subscription_id: string`

          - `Gcp object`

            Asserting party: the GCP project the organization is bound to.

            - `type: optional "gcp"`

              default: gcp

            - `project_number: string`

          - `Oidc object`

            Asserting party: a customer-registered OIDC federation issuer.

            - `type: optional "oidc"`

              default: oidc

            - `issuer: optional string or null`

              The federation issuer's URL. Null when the presented credential failed verification.

        - `ip_address: optional string or null`

        - `subject: optional string or null`

          The provider's verified identifier for the caller; its form depends on the provider.

        - `user_agent: optional string or null`

      - `AttestedDeviceActor object`

        An attested mobile device authenticated via Apple App Attest.

        - `type: optional "attested_device_actor"`

          default: attested_device_actor

        - `external_client_id: string`

        - `kid_hash: string`

        - `ip_address: optional string or null`

        - `user_agent: optional string or null`

    - `id: optional string`

      Unique identifier for the activity e.g. 'activity_abcd1234'

    - `catch_all_profile_id: optional string or null`

      Tagged ID (cmsp_...) of the profile applied to users in no listed group; unset when the list has no catch-all.

    - `created_at: optional string`

      When this activity occurred.

      format: date-time

    - `current_list_etag: optional string or null`

      The assignment list's version tag immediately after this change.

    - `organization_id: optional string or null`

      Organization ID this activity is associated with

    - `organization_uuid: optional string or null`

      Organization UUID where the activity occurred. Null when the activity is not tied to an organization (for example, login and logout events or calls to the Compliance API).

    - `previous_list_etag: optional string or null`

      The assignment list's version tag immediately before this change.

    - `ranked: optional array of object`

      The new ranked list, in rank order.

      - `group_id: string`

        Tagged ID (rbac_group_...) of the user group.

      - `profile_id: string`

        Tagged ID (cmsp_...) of the settings profile.

  - `OrgClaudeCodeManagedSettingsModeUpdated object`

    The organization's Claude Code managed-settings serving mode was switched between the single organization-wide settings document and group-based profiles.

    - `type: optional "org_claude_code_managed_settings_mode_updated"`

      default: org_claude_code_managed_settings_mode_updated

    - `actor: APIActor or UserActor or UnauthenticatedUserActor or 9 more`

      - `APIActor object`

        - `type: optional "api_actor"`

          default: api_actor

        - `api_key_id: string`

        - `ip_address: string`

        - `user_agent: string`

      - `UserActor object`

        - `type: optional "user_actor"`

          default: user_actor

        - `email_address: string`

          format: email

        - `ip_address: string`

        - `user_agent: string`

        - `user_id: string`

      - `UnauthenticatedUserActor object`

        - `type: optional "unauthenticated_user_actor"`

          default: unauthenticated_user_actor

        - `ip_address: string`

        - `user_agent: string`

        - `unauthenticated_email_address: optional string or null`

          format: email

      - `AnthropicActor object`

        - `type: optional "anthropic_actor"`

          default: anthropic_actor

        - `email_address: optional string or null`

          format: email

      - `SystemActor object`

        Automated background processing performed by Anthropic systems, acting
        without a user or customer credential.

        - `type: optional "system_actor"`

          default: system_actor

        - `service: optional string or null`

          Name of the automated process that performed the action, when known.

      - `AgentActor object`

        An agent acting under its own identity rather than a user's.

        - `type: optional "agent_actor"`

          default: agent_actor

        - `agent_id: string`

          The agent's ID, such as "cagt_01HX...".

      - `AdminAPIKeyActor object`

        - `type: optional "admin_api_key_actor"`

          default: admin_api_key_actor

        - `admin_api_key_id: string`

        - `ip_address: string`

        - `user_agent: string`

      - `ServiceAccountActor object`

        - `type: optional "service_account_actor"`

          default: service_account_actor

        - `ip_address: string`

        - `service_account_id: string`

        - `user_agent: string`

      - `ScimDirectorySyncActor object`

        - `type: optional "scim_directory_sync_actor"`

          default: scim_directory_sync_actor

        - `directory_id: string`

        - `workos_event_id: string`

        - `idp_connection_type: optional string or null`

      - `FederatedIdentityActor object`

        A federated external workload authenticated via a verified OIDC token.

        Carries the verified issuer, subject, and audience claims from the
        presented JWT.

        - `type: optional "federated_identity_actor"`

          default: federated_identity_actor

        - `issuer: string`

        - `subject: string`

        - `audience: optional array of string`

        - `ip_address: optional string or null`

        - `user_agent: optional string or null`

      - `FederatedActor object`

        An external identity asserted by a trusted provider — a cloud-provider
        gateway or a customer-registered federation issuer — acting without an
        Anthropic-provisioned account or service account.

        - `type: optional "federated_actor"`

          default: federated_actor

        - `provider: Aws or Azure or Gcp or Oidc`

          - `Aws object`

            Asserting party: the AWS account the organization is bound to.

            - `type: optional "aws"`

              default: aws

            - `account_id: string`

            - `signed_principal: string`

              The AWS-signed ARN of the IAM principal that requested the token.

          - `Azure object`

            Asserting party: the Azure subscription the organization is bound to.

            - `type: optional "azure"`

              default: azure

            - `subscription_id: string`

          - `Gcp object`

            Asserting party: the GCP project the organization is bound to.

            - `type: optional "gcp"`

              default: gcp

            - `project_number: string`

          - `Oidc object`

            Asserting party: a customer-registered OIDC federation issuer.

            - `type: optional "oidc"`

              default: oidc

            - `issuer: optional string or null`

              The federation issuer's URL. Null when the presented credential failed verification.

        - `ip_address: optional string or null`

        - `subject: optional string or null`

          The provider's verified identifier for the caller; its form depends on the provider.

        - `user_agent: optional string or null`

      - `AttestedDeviceActor object`

        An attested mobile device authenticated via Apple App Attest.

        - `type: optional "attested_device_actor"`

          default: attested_device_actor

        - `external_client_id: string`

        - `kid_hash: string`

        - `ip_address: optional string or null`

        - `user_agent: optional string or null`

    - `current_mode: "group_based" or "org_level" or "unspecified"`

      The serving mode immediately after this change.

      - `"group_based"`

      - `"org_level"`

      - `"unspecified"`

    - `previous_mode: "group_based" or "org_level" or "unspecified"`

      The serving mode immediately before this change.

      - `"group_based"`

      - `"org_level"`

      - `"unspecified"`

    - `id: optional string`

      Unique identifier for the activity e.g. 'activity_abcd1234'

    - `created_at: optional string`

      When this activity occurred.

      format: date-time

    - `organization_id: optional string or null`

      Organization ID this activity is associated with

    - `organization_uuid: optional string or null`

      Organization UUID where the activity occurred. Null when the activity is not tied to an organization (for example, login and logout events or calls to the Compliance API).

  - `OrgClaudeCodeManagedSettingsProfileCreated object`

    A Claude Code managed-settings profile was created for the organization. Profile contents are referenced by identifier and version; the settings document itself is not part of the activity record.

    - `type: optional "org_claude_code_managed_settings_profile_created"`

      default: org_claude_code_managed_settings_profile_created

    - `actor: APIActor or UserActor or UnauthenticatedUserActor or 9 more`

      - `APIActor object`

        - `type: optional "api_actor"`

          default: api_actor

        - `api_key_id: string`

        - `ip_address: string`

        - `user_agent: string`

      - `UserActor object`

        - `type: optional "user_actor"`

          default: user_actor

        - `email_address: string`

          format: email

        - `ip_address: string`

        - `user_agent: string`

        - `user_id: string`

      - `UnauthenticatedUserActor object`

        - `type: optional "unauthenticated_user_actor"`

          default: unauthenticated_user_actor

        - `ip_address: string`

        - `user_agent: string`

        - `unauthenticated_email_address: optional string or null`

          format: email

      - `AnthropicActor object`

        - `type: optional "anthropic_actor"`

          default: anthropic_actor

        - `email_address: optional string or null`

          format: email

      - `SystemActor object`

        Automated background processing performed by Anthropic systems, acting
        without a user or customer credential.

        - `type: optional "system_actor"`

          default: system_actor

        - `service: optional string or null`

          Name of the automated process that performed the action, when known.

      - `AgentActor object`

        An agent acting under its own identity rather than a user's.

        - `type: optional "agent_actor"`

          default: agent_actor

        - `agent_id: string`

          The agent's ID, such as "cagt_01HX...".

      - `AdminAPIKeyActor object`

        - `type: optional "admin_api_key_actor"`

          default: admin_api_key_actor

        - `admin_api_key_id: string`

        - `ip_address: string`

        - `user_agent: string`

      - `ServiceAccountActor object`

        - `type: optional "service_account_actor"`

          default: service_account_actor

        - `ip_address: string`

        - `service_account_id: string`

        - `user_agent: string`

      - `ScimDirectorySyncActor object`

        - `type: optional "scim_directory_sync_actor"`

          default: scim_directory_sync_actor

        - `directory_id: string`

        - `workos_event_id: string`

        - `idp_connection_type: optional string or null`

      - `FederatedIdentityActor object`

        A federated external workload authenticated via a verified OIDC token.

        Carries the verified issuer, subject, and audience claims from the
        presented JWT.

        - `type: optional "federated_identity_actor"`

          default: federated_identity_actor

        - `issuer: string`

        - `subject: string`

        - `audience: optional array of string`

        - `ip_address: optional string or null`

        - `user_agent: optional string or null`

      - `FederatedActor object`

        An external identity asserted by a trusted provider — a cloud-provider
        gateway or a customer-registered federation issuer — acting without an
        Anthropic-provisioned account or service account.

        - `type: optional "federated_actor"`

          default: federated_actor

        - `provider: Aws or Azure or Gcp or Oidc`

          - `Aws object`

            Asserting party: the AWS account the organization is bound to.

            - `type: optional "aws"`

              default: aws

            - `account_id: string`

            - `signed_principal: string`

              The AWS-signed ARN of the IAM principal that requested the token.

          - `Azure object`

            Asserting party: the Azure subscription the organization is bound to.

            - `type: optional "azure"`

              default: azure

            - `subscription_id: string`

          - `Gcp object`

            Asserting party: the GCP project the organization is bound to.

            - `type: optional "gcp"`

              default: gcp

            - `project_number: string`

          - `Oidc object`

            Asserting party: a customer-registered OIDC federation issuer.

            - `type: optional "oidc"`

              default: oidc

            - `issuer: optional string or null`

              The federation issuer's URL. Null when the presented credential failed verification.

        - `ip_address: optional string or null`

        - `subject: optional string or null`

          The provider's verified identifier for the caller; its form depends on the provider.

        - `user_agent: optional string or null`

      - `AttestedDeviceActor object`

        An attested mobile device authenticated via Apple App Attest.

        - `type: optional "attested_device_actor"`

          default: attested_device_actor

        - `external_client_id: string`

        - `kid_hash: string`

        - `ip_address: optional string or null`

        - `user_agent: optional string or null`

    - `current_version: number`

      The profile's initial version number.

    - `profile_id: string`

      Tagged ID (cmsp_...) of the created profile.

    - `id: optional string`

      Unique identifier for the activity e.g. 'activity_abcd1234'

    - `attestations: optional array of object`

      Legal attestations given with this change, such as "safe_for_phi"; empty when the request carried none.

      - `type: string`

        Attestation type, such as "safe_for_phi" (acceptance of the HIPAA notice shown for the change).

      - `content_hash: string`

        Digest of the legal text that was accepted, identifying its version, as the actor's client reported it (not verified against a known document).

    - `created_at: optional string`

      When this activity occurred.

      format: date-time

    - `organization_id: optional string or null`

      Organization ID this activity is associated with

    - `organization_uuid: optional string or null`

      Organization UUID where the activity occurred. Null when the activity is not tied to an organization (for example, login and logout events or calls to the Compliance API).

  - `OrgClaudeCodeManagedSettingsProfileDeleted object`

    A Claude Code managed-settings profile was deleted.

    - `type: optional "org_claude_code_managed_settings_profile_deleted"`

      default: org_claude_code_managed_settings_profile_deleted

    - `actor: APIActor or UserActor or UnauthenticatedUserActor or 9 more`

      - `APIActor object`

        - `type: optional "api_actor"`

          default: api_actor

        - `api_key_id: string`

        - `ip_address: string`

        - `user_agent: string`

      - `UserActor object`

        - `type: optional "user_actor"`

          default: user_actor

        - `email_address: string`

          format: email

        - `ip_address: string`

        - `user_agent: string`

        - `user_id: string`

      - `UnauthenticatedUserActor object`

        - `type: optional "unauthenticated_user_actor"`

          default: unauthenticated_user_actor

        - `ip_address: string`

        - `user_agent: string`

        - `unauthenticated_email_address: optional string or null`

          format: email

      - `AnthropicActor object`

        - `type: optional "anthropic_actor"`

          default: anthropic_actor

        - `email_address: optional string or null`

          format: email

      - `SystemActor object`

        Automated background processing performed by Anthropic systems, acting
        without a user or customer credential.

        - `type: optional "system_actor"`

          default: system_actor

        - `service: optional string or null`

          Name of the automated process that performed the action, when known.

      - `AgentActor object`

        An agent acting under its own identity rather than a user's.

        - `type: optional "agent_actor"`

          default: agent_actor

        - `agent_id: string`

          The agent's ID, such as "cagt_01HX...".

      - `AdminAPIKeyActor object`

        - `type: optional "admin_api_key_actor"`

          default: admin_api_key_actor

        - `admin_api_key_id: string`

        - `ip_address: string`

        - `user_agent: string`

      - `ServiceAccountActor object`

        - `type: optional "service_account_actor"`

          default: service_account_actor

        - `ip_address: string`

        - `service_account_id: string`

        - `user_agent: string`

      - `ScimDirectorySyncActor object`

        - `type: optional "scim_directory_sync_actor"`

          default: scim_directory_sync_actor

        - `directory_id: string`

        - `workos_event_id: string`

        - `idp_connection_type: optional string or null`

      - `FederatedIdentityActor object`

        A federated external workload authenticated via a verified OIDC token.

        Carries the verified issuer, subject, and audience claims from the
        presented JWT.

        - `type: optional "federated_identity_actor"`

          default: federated_identity_actor

        - `issuer: string`

        - `subject: string`

        - `audience: optional array of string`

        - `ip_address: optional string or null`

        - `user_agent: optional string or null`

      - `FederatedActor object`

        An external identity asserted by a trusted provider — a cloud-provider
        gateway or a customer-registered federation issuer — acting without an
        Anthropic-provisioned account or service account.

        - `type: optional "federated_actor"`

          default: federated_actor

        - `provider: Aws or Azure or Gcp or Oidc`

          - `Aws object`

            Asserting party: the AWS account the organization is bound to.

            - `type: optional "aws"`

              default: aws

            - `account_id: string`

            - `signed_principal: string`

              The AWS-signed ARN of the IAM principal that requested the token.

          - `Azure object`

            Asserting party: the Azure subscription the organization is bound to.

            - `type: optional "azure"`

              default: azure

            - `subscription_id: string`

          - `Gcp object`

            Asserting party: the GCP project the organization is bound to.

            - `type: optional "gcp"`

              default: gcp

            - `project_number: string`

          - `Oidc object`

            Asserting party: a customer-registered OIDC federation issuer.

            - `type: optional "oidc"`

              default: oidc

            - `issuer: optional string or null`

              The federation issuer's URL. Null when the presented credential failed verification.

        - `ip_address: optional string or null`

        - `subject: optional string or null`

          The provider's verified identifier for the caller; its form depends on the provider.

        - `user_agent: optional string or null`

      - `AttestedDeviceActor object`

        An attested mobile device authenticated via Apple App Attest.

        - `type: optional "attested_device_actor"`

          default: attested_device_actor

        - `external_client_id: string`

        - `kid_hash: string`

        - `ip_address: optional string or null`

        - `user_agent: optional string or null`

    - `current_version: number`

      The version number the deletion recorded.

    - `previous_version: number`

      The profile's last live version number before the deletion.

    - `profile_id: string`

      Tagged ID (cmsp_...) of the deleted profile.

    - `id: optional string`

      Unique identifier for the activity e.g. 'activity_abcd1234'

    - `created_at: optional string`

      When this activity occurred.

      format: date-time

    - `organization_id: optional string or null`

      Organization ID this activity is associated with

    - `organization_uuid: optional string or null`

      Organization UUID where the activity occurred. Null when the activity is not tied to an organization (for example, login and logout events or calls to the Compliance API).

  - `OrgClaudeCodeManagedSettingsProfileUpdated object`

    A Claude Code managed-settings profile was updated (renamed, or its settings document replaced). Profile contents are referenced by identifier and version; the settings document itself is not part of the activity record.

    - `type: optional "org_claude_code_managed_settings_profile_updated"`

      default: org_claude_code_managed_settings_profile_updated

    - `actor: APIActor or UserActor or UnauthenticatedUserActor or 9 more`

      - `APIActor object`

        - `type: optional "api_actor"`

          default: api_actor

        - `api_key_id: string`

        - `ip_address: string`

        - `user_agent: string`

      - `UserActor object`

        - `type: optional "user_actor"`

          default: user_actor

        - `email_address: string`

          format: email

        - `ip_address: string`

        - `user_agent: string`

        - `user_id: string`

      - `UnauthenticatedUserActor object`

        - `type: optional "unauthenticated_user_actor"`

          default: unauthenticated_user_actor

        - `ip_address: string`

        - `user_agent: string`

        - `unauthenticated_email_address: optional string or null`

          format: email

      - `AnthropicActor object`

        - `type: optional "anthropic_actor"`

          default: anthropic_actor

        - `email_address: optional string or null`

          format: email

      - `SystemActor object`

        Automated background processing performed by Anthropic systems, acting
        without a user or customer credential.

        - `type: optional "system_actor"`

          default: system_actor

        - `service: optional string or null`

          Name of the automated process that performed the action, when known.

      - `AgentActor object`

        An agent acting under its own identity rather than a user's.

        - `type: optional "agent_actor"`

          default: agent_actor

        - `agent_id: string`

          The agent's ID, such as "cagt_01HX...".

      - `AdminAPIKeyActor object`

        - `type: optional "admin_api_key_actor"`

          default: admin_api_key_actor

        - `admin_api_key_id: string`

        - `ip_address: string`

        - `user_agent: string`

      - `ServiceAccountActor object`

        - `type: optional "service_account_actor"`

          default: service_account_actor

        - `ip_address: string`

        - `service_account_id: string`

        - `user_agent: string`

      - `ScimDirectorySyncActor object`

        - `type: optional "scim_directory_sync_actor"`

          default: scim_directory_sync_actor

        - `directory_id: string`

        - `workos_event_id: string`

        - `idp_connection_type: optional string or null`

      - `FederatedIdentityActor object`

        A federated external workload authenticated via a verified OIDC token.

        Carries the verified issuer, subject, and audience claims from the
        presented JWT.

        - `type: optional "federated_identity_actor"`

          default: federated_identity_actor

        - `issuer: string`

        - `subject: string`

        - `audience: optional array of string`

        - `ip_address: optional string or null`

        - `user_agent: optional string or null`

      - `FederatedActor object`

        An external identity asserted by a trusted provider — a cloud-provider
        gateway or a customer-registered federation issuer — acting without an
        Anthropic-provisioned account or service account.

        - `type: optional "federated_actor"`

          default: federated_actor

        - `provider: Aws or Azure or Gcp or Oidc`

          - `Aws object`

            Asserting party: the AWS account the organization is bound to.

            - `type: optional "aws"`

              default: aws

            - `account_id: string`

            - `signed_principal: string`

              The AWS-signed ARN of the IAM principal that requested the token.

          - `Azure object`

            Asserting party: the Azure subscription the organization is bound to.

            - `type: optional "azure"`

              default: azure

            - `subscription_id: string`

          - `Gcp object`

            Asserting party: the GCP project the organization is bound to.

            - `type: optional "gcp"`

              default: gcp

            - `project_number: string`

          - `Oidc object`

            Asserting party: a customer-registered OIDC federation issuer.

            - `type: optional "oidc"`

              default: oidc

            - `issuer: optional string or null`

              The federation issuer's URL. Null when the presented credential failed verification.

        - `ip_address: optional string or null`

        - `subject: optional string or null`

          The provider's verified identifier for the caller; its form depends on the provider.

        - `user_agent: optional string or null`

      - `AttestedDeviceActor object`

        An attested mobile device authenticated via Apple App Attest.

        - `type: optional "attested_device_actor"`

          default: attested_device_actor

        - `external_client_id: string`

        - `kid_hash: string`

        - `ip_address: optional string or null`

        - `user_agent: optional string or null`

    - `current_version: number`

      The profile's version number immediately after this change.

    - `previous_version: number`

      The profile's version number immediately before this change.

    - `profile_id: string`

      Tagged ID (cmsp_...) of the updated profile.

    - `id: optional string`

      Unique identifier for the activity e.g. 'activity_abcd1234'

    - `attestations: optional array of object`

      Legal attestations given with this change, such as "safe_for_phi"; empty when the request carried none.

      - `type: string`

        Attestation type, such as "safe_for_phi" (acceptance of the HIPAA notice shown for the change).

      - `content_hash: string`

        Digest of the legal text that was accepted, identifying its version, as the actor's client reported it (not verified against a known document).

    - `created_at: optional string`

      When this activity occurred.

      format: date-time

    - `organization_id: optional string or null`

      Organization ID this activity is associated with

    - `organization_uuid: optional string or null`

      Organization UUID where the activity occurred. Null when the activity is not tied to an organization (for example, login and logout events or calls to the Compliance API).

    - `updated_fields: optional array of string`

      Which fields the update carried: "name", "settings", or both. A field written with its existing value is still listed; this records what the request wrote, not a value diff.

  - `OrgClaudeCodeZeroDataRetentionDisabled object`

    A primary owner disabled zero data retention for Claude Code, so Claude Code content is retained according to the organization's data retention settings.

    - `type: optional "org_claude_code_zero_data_retention_disabled"`

      default: org_claude_code_zero_data_retention_disabled

    - `actor: APIActor or UserActor or UnauthenticatedUserActor or 9 more`

      - `APIActor object`

        - `type: optional "api_actor"`

          default: api_actor

        - `api_key_id: string`

        - `ip_address: string`

        - `user_agent: string`

      - `UserActor object`

        - `type: optional "user_actor"`

          default: user_actor

        - `email_address: string`

          format: email

        - `ip_address: string`

        - `user_agent: string`

        - `user_id: string`

      - `UnauthenticatedUserActor object`

        - `type: optional "unauthenticated_user_actor"`

          default: unauthenticated_user_actor

        - `ip_address: string`

        - `user_agent: string`

        - `unauthenticated_email_address: optional string or null`

          format: email

      - `AnthropicActor object`

        - `type: optional "anthropic_actor"`

          default: anthropic_actor

        - `email_address: optional string or null`

          format: email

      - `SystemActor object`

        Automated background processing performed by Anthropic systems, acting
        without a user or customer credential.

        - `type: optional "system_actor"`

          default: system_actor

        - `service: optional string or null`

          Name of the automated process that performed the action, when known.

      - `AgentActor object`

        An agent acting under its own identity rather than a user's.

        - `type: optional "agent_actor"`

          default: agent_actor

        - `agent_id: string`

          The agent's ID, such as "cagt_01HX...".

      - `AdminAPIKeyActor object`

        - `type: optional "admin_api_key_actor"`

          default: admin_api_key_actor

        - `admin_api_key_id: string`

        - `ip_address: string`

        - `user_agent: string`

      - `ServiceAccountActor object`

        - `type: optional "service_account_actor"`

          default: service_account_actor

        - `ip_address: string`

        - `service_account_id: string`

        - `user_agent: string`

      - `ScimDirectorySyncActor object`

        - `type: optional "scim_directory_sync_actor"`

          default: scim_directory_sync_actor

        - `directory_id: string`

        - `workos_event_id: string`

        - `idp_connection_type: optional string or null`

      - `FederatedIdentityActor object`

        A federated external workload authenticated via a verified OIDC token.

        Carries the verified issuer, subject, and audience claims from the
        presented JWT.

        - `type: optional "federated_identity_actor"`

          default: federated_identity_actor

        - `issuer: string`

        - `subject: string`

        - `audience: optional array of string`

        - `ip_address: optional string or null`

        - `user_agent: optional string or null`

      - `FederatedActor object`

        An external identity asserted by a trusted provider — a cloud-provider
        gateway or a customer-registered federation issuer — acting without an
        Anthropic-provisioned account or service account.

        - `type: optional "federated_actor"`

          default: federated_actor

        - `provider: Aws or Azure or Gcp or Oidc`

          - `Aws object`

            Asserting party: the AWS account the organization is bound to.

            - `type: optional "aws"`

              default: aws

            - `account_id: string`

            - `signed_principal: string`

              The AWS-signed ARN of the IAM principal that requested the token.

          - `Azure object`

            Asserting party: the Azure subscription the organization is bound to.

            - `type: optional "azure"`

              default: azure

            - `subscription_id: string`

          - `Gcp object`

            Asserting party: the GCP project the organization is bound to.

            - `type: optional "gcp"`

              default: gcp

            - `project_number: string`

          - `Oidc object`

            Asserting party: a customer-registered OIDC federation issuer.

            - `type: optional "oidc"`

              default: oidc

            - `issuer: optional string or null`

              The federation issuer's URL. Null when the presented credential failed verification.

        - `ip_address: optional string or null`

        - `subject: optional string or null`

          The provider's verified identifier for the caller; its form depends on the provider.

        - `user_agent: optional string or null`

      - `AttestedDeviceActor object`

        An attested mobile device authenticated via Apple App Attest.

        - `type: optional "attested_device_actor"`

          default: attested_device_actor

        - `external_client_id: string`

        - `kid_hash: string`

        - `ip_address: optional string or null`

        - `user_agent: optional string or null`

    - `id: optional string`

      Unique identifier for the activity e.g. 'activity_abcd1234'

    - `created_at: optional string`

      When this activity occurred.

      format: date-time

    - `organization_id: optional string or null`

      Organization ID this activity is associated with

    - `organization_uuid: optional string or null`

      Organization UUID where the activity occurred. Null when the activity is not tied to an organization (for example, login and logout events or calls to the Compliance API).

  - `OrgComplianceAPISettingsUpdated object`

    Organization compliance API settings were updated.

    - `type: optional "org_compliance_api_settings_updated"`

      default: org_compliance_api_settings_updated

    - `actor: APIActor or UserActor or UnauthenticatedUserActor or 9 more`

      - `APIActor object`

        - `type: optional "api_actor"`

          default: api_actor

        - `api_key_id: string`

        - `ip_address: string`

        - `user_agent: string`

      - `UserActor object`

        - `type: optional "user_actor"`

          default: user_actor

        - `email_address: string`

          format: email

        - `ip_address: string`

        - `user_agent: string`

        - `user_id: string`

      - `UnauthenticatedUserActor object`

        - `type: optional "unauthenticated_user_actor"`

          default: unauthenticated_user_actor

        - `ip_address: string`

        - `user_agent: string`

        - `unauthenticated_email_address: optional string or null`

          format: email

      - `AnthropicActor object`

        - `type: optional "anthropic_actor"`

          default: anthropic_actor

        - `email_address: optional string or null`

          format: email

      - `SystemActor object`

        Automated background processing performed by Anthropic systems, acting
        without a user or customer credential.

        - `type: optional "system_actor"`

          default: system_actor

        - `service: optional string or null`

          Name of the automated process that performed the action, when known.

      - `AgentActor object`

        An agent acting under its own identity rather than a user's.

        - `type: optional "agent_actor"`

          default: agent_actor

        - `agent_id: string`

          The agent's ID, such as "cagt_01HX...".

      - `AdminAPIKeyActor object`

        - `type: optional "admin_api_key_actor"`

          default: admin_api_key_actor

        - `admin_api_key_id: string`

        - `ip_address: string`

        - `user_agent: string`

      - `ServiceAccountActor object`

        - `type: optional "service_account_actor"`

          default: service_account_actor

        - `ip_address: string`

        - `service_account_id: string`

        - `user_agent: string`

      - `ScimDirectorySyncActor object`

        - `type: optional "scim_directory_sync_actor"`

          default: scim_directory_sync_actor

        - `directory_id: string`

        - `workos_event_id: string`

        - `idp_connection_type: optional string or null`

      - `FederatedIdentityActor object`

        A federated external workload authenticated via a verified OIDC token.

        Carries the verified issuer, subject, and audience claims from the
        presented JWT.

        - `type: optional "federated_identity_actor"`

          default: federated_identity_actor

        - `issuer: string`

        - `subject: string`

        - `audience: optional array of string`

        - `ip_address: optional string or null`

        - `user_agent: optional string or null`

      - `FederatedActor object`

        An external identity asserted by a trusted provider — a cloud-provider
        gateway or a customer-registered federation issuer — acting without an
        Anthropic-provisioned account or service account.

        - `type: optional "federated_actor"`

          default: federated_actor

        - `provider: Aws or Azure or Gcp or Oidc`

          - `Aws object`

            Asserting party: the AWS account the organization is bound to.

            - `type: optional "aws"`

              default: aws

            - `account_id: string`

            - `signed_principal: string`

              The AWS-signed ARN of the IAM principal that requested the token.

          - `Azure object`

            Asserting party: the Azure subscription the organization is bound to.

            - `type: optional "azure"`

              default: azure

            - `subscription_id: string`

          - `Gcp object`

            Asserting party: the GCP project the organization is bound to.

            - `type: optional "gcp"`

              default: gcp

            - `project_number: string`

          - `Oidc object`

            Asserting party: a customer-registered OIDC federation issuer.

            - `type: optional "oidc"`

              default: oidc

            - `issuer: optional string or null`

              The federation issuer's URL. Null when the presented credential failed verification.

        - `ip_address: optional string or null`

        - `subject: optional string or null`

          The provider's verified identifier for the caller; its form depends on the provider.

        - `user_agent: optional string or null`

      - `AttestedDeviceActor object`

        An attested mobile device authenticated via Apple App Attest.

        - `type: optional "attested_device_actor"`

          default: attested_device_actor

        - `external_client_id: string`

        - `kid_hash: string`

        - `ip_address: optional string or null`

        - `user_agent: optional string or null`

    - `id: optional string`

      Unique identifier for the activity e.g. 'activity_abcd1234'

    - `compliance_api_enabled: optional boolean or null`

      Whether the compliance API is enabled for the organization after this change.

    - `compliance_api_logging_enabled: optional boolean or null`

      Whether compliance activity logging is enabled for the organization after this change.

    - `created_at: optional string`

      When this activity occurred.

      format: date-time

    - `organization_id: optional string or null`

      Organization ID this activity is associated with

    - `organization_uuid: optional string or null`

      Organization UUID where the activity occurred. Null when the activity is not tied to an organization (for example, login and logout events or calls to the Compliance API).

  - `OrgConnectorDomainGuardUpdated object`

    Enterprise admin changed whether connectors are restricted to verified domains.

    - `type: optional "org_connector_domain_guard_updated"`

      default: org_connector_domain_guard_updated

    - `actor: APIActor or UserActor or UnauthenticatedUserActor or 9 more`

      - `APIActor object`

        - `type: optional "api_actor"`

          default: api_actor

        - `api_key_id: string`

        - `ip_address: string`

        - `user_agent: string`

      - `UserActor object`

        - `type: optional "user_actor"`

          default: user_actor

        - `email_address: string`

          format: email

        - `ip_address: string`

        - `user_agent: string`

        - `user_id: string`

      - `UnauthenticatedUserActor object`

        - `type: optional "unauthenticated_user_actor"`

          default: unauthenticated_user_actor

        - `ip_address: string`

        - `user_agent: string`

        - `unauthenticated_email_address: optional string or null`

          format: email

      - `AnthropicActor object`

        - `type: optional "anthropic_actor"`

          default: anthropic_actor

        - `email_address: optional string or null`

          format: email

      - `SystemActor object`

        Automated background processing performed by Anthropic systems, acting
        without a user or customer credential.

        - `type: optional "system_actor"`

          default: system_actor

        - `service: optional string or null`

          Name of the automated process that performed the action, when known.

      - `AgentActor object`

        An agent acting under its own identity rather than a user's.

        - `type: optional "agent_actor"`

          default: agent_actor

        - `agent_id: string`

          The agent's ID, such as "cagt_01HX...".

      - `AdminAPIKeyActor object`

        - `type: optional "admin_api_key_actor"`

          default: admin_api_key_actor

        - `admin_api_key_id: string`

        - `ip_address: string`

        - `user_agent: string`

      - `ServiceAccountActor object`

        - `type: optional "service_account_actor"`

          default: service_account_actor

        - `ip_address: string`

        - `service_account_id: string`

        - `user_agent: string`

      - `ScimDirectorySyncActor object`

        - `type: optional "scim_directory_sync_actor"`

          default: scim_directory_sync_actor

        - `directory_id: string`

        - `workos_event_id: string`

        - `idp_connection_type: optional string or null`

      - `FederatedIdentityActor object`

        A federated external workload authenticated via a verified OIDC token.

        Carries the verified issuer, subject, and audience claims from the
        presented JWT.

        - `type: optional "federated_identity_actor"`

          default: federated_identity_actor

        - `issuer: string`

        - `subject: string`

        - `audience: optional array of string`

        - `ip_address: optional string or null`

        - `user_agent: optional string or null`

      - `FederatedActor object`

        An external identity asserted by a trusted provider — a cloud-provider
        gateway or a customer-registered federation issuer — acting without an
        Anthropic-provisioned account or service account.

        - `type: optional "federated_actor"`

          default: federated_actor

        - `provider: Aws or Azure or Gcp or Oidc`

          - `Aws object`

            Asserting party: the AWS account the organization is bound to.

            - `type: optional "aws"`

              default: aws

            - `account_id: string`

            - `signed_principal: string`

              The AWS-signed ARN of the IAM principal that requested the token.

          - `Azure object`

            Asserting party: the Azure subscription the organization is bound to.

            - `type: optional "azure"`

              default: azure

            - `subscription_id: string`

          - `Gcp object`

            Asserting party: the GCP project the organization is bound to.

            - `type: optional "gcp"`

              default: gcp

            - `project_number: string`

          - `Oidc object`

            Asserting party: a customer-registered OIDC federation issuer.

            - `type: optional "oidc"`

              default: oidc

            - `issuer: optional string or null`

              The federation issuer's URL. Null when the presented credential failed verification.

        - `ip_address: optional string or null`

        - `subject: optional string or null`

          The provider's verified identifier for the caller; its form depends on the provider.

        - `user_agent: optional string or null`

      - `AttestedDeviceActor object`

        An attested mobile device authenticated via Apple App Attest.

        - `type: optional "attested_device_actor"`

          default: attested_device_actor

        - `external_client_id: string`

        - `kid_hash: string`

        - `ip_address: optional string or null`

        - `user_agent: optional string or null`

    - `enforced: boolean`

    - `id: optional string`

      Unique identifier for the activity e.g. 'activity_abcd1234'

    - `created_at: optional string`

      When this activity occurred.

      format: date-time

    - `organization_id: optional string or null`

      Organization ID this activity is associated with

    - `organization_uuid: optional string or null`

      Organization UUID where the activity occurred. Null when the activity is not tied to an organization (for example, login and logout events or calls to the Compliance API).

  - `OrgCoworkActWithoutAskingModeDisabled object`

    The "Act without asking" mode in Cowork was disabled for the organization, so members can no longer let Claude act without asking for approval.

    - `type: optional "org_cowork_act_without_asking_mode_disabled"`

      default: org_cowork_act_without_asking_mode_disabled

    - `actor: APIActor or UserActor or UnauthenticatedUserActor or 9 more`

      - `APIActor object`

        - `type: optional "api_actor"`

          default: api_actor

        - `api_key_id: string`

        - `ip_address: string`

        - `user_agent: string`

      - `UserActor object`

        - `type: optional "user_actor"`

          default: user_actor

        - `email_address: string`

          format: email

        - `ip_address: string`

        - `user_agent: string`

        - `user_id: string`

      - `UnauthenticatedUserActor object`

        - `type: optional "unauthenticated_user_actor"`

          default: unauthenticated_user_actor

        - `ip_address: string`

        - `user_agent: string`

        - `unauthenticated_email_address: optional string or null`

          format: email

      - `AnthropicActor object`

        - `type: optional "anthropic_actor"`

          default: anthropic_actor

        - `email_address: optional string or null`

          format: email

      - `SystemActor object`

        Automated background processing performed by Anthropic systems, acting
        without a user or customer credential.

        - `type: optional "system_actor"`

          default: system_actor

        - `service: optional string or null`

          Name of the automated process that performed the action, when known.

      - `AgentActor object`

        An agent acting under its own identity rather than a user's.

        - `type: optional "agent_actor"`

          default: agent_actor

        - `agent_id: string`

          The agent's ID, such as "cagt_01HX...".

      - `AdminAPIKeyActor object`

        - `type: optional "admin_api_key_actor"`

          default: admin_api_key_actor

        - `admin_api_key_id: string`

        - `ip_address: string`

        - `user_agent: string`

      - `ServiceAccountActor object`

        - `type: optional "service_account_actor"`

          default: service_account_actor

        - `ip_address: string`

        - `service_account_id: string`

        - `user_agent: string`

      - `ScimDirectorySyncActor object`

        - `type: optional "scim_directory_sync_actor"`

          default: scim_directory_sync_actor

        - `directory_id: string`

        - `workos_event_id: string`

        - `idp_connection_type: optional string or null`

      - `FederatedIdentityActor object`

        A federated external workload authenticated via a verified OIDC token.

        Carries the verified issuer, subject, and audience claims from the
        presented JWT.

        - `type: optional "federated_identity_actor"`

          default: federated_identity_actor

        - `issuer: string`

        - `subject: string`

        - `audience: optional array of string`

        - `ip_address: optional string or null`

        - `user_agent: optional string or null`

      - `FederatedActor object`

        An external identity asserted by a trusted provider — a cloud-provider
        gateway or a customer-registered federation issuer — acting without an
        Anthropic-provisioned account or service account.

        - `type: optional "federated_actor"`

          default: federated_actor

        - `provider: Aws or Azure or Gcp or Oidc`

          - `Aws object`

            Asserting party: the AWS account the organization is bound to.

            - `type: optional "aws"`

              default: aws

            - `account_id: string`

            - `signed_principal: string`

              The AWS-signed ARN of the IAM principal that requested the token.

          - `Azure object`

            Asserting party: the Azure subscription the organization is bound to.

            - `type: optional "azure"`

              default: azure

            - `subscription_id: string`

          - `Gcp object`

            Asserting party: the GCP project the organization is bound to.

            - `type: optional "gcp"`

              default: gcp

            - `project_number: string`

          - `Oidc object`

            Asserting party: a customer-registered OIDC federation issuer.

            - `type: optional "oidc"`

              default: oidc

            - `issuer: optional string or null`

              The federation issuer's URL. Null when the presented credential failed verification.

        - `ip_address: optional string or null`

        - `subject: optional string or null`

          The provider's verified identifier for the caller; its form depends on the provider.

        - `user_agent: optional string or null`

      - `AttestedDeviceActor object`

        An attested mobile device authenticated via Apple App Attest.

        - `type: optional "attested_device_actor"`

          default: attested_device_actor

        - `external_client_id: string`

        - `kid_hash: string`

        - `ip_address: optional string or null`

        - `user_agent: optional string or null`

    - `id: optional string`

      Unique identifier for the activity e.g. 'activity_abcd1234'

    - `created_at: optional string`

      When this activity occurred.

      format: date-time

    - `organization_id: optional string or null`

      Organization ID this activity is associated with

    - `organization_uuid: optional string or null`

      Organization UUID where the activity occurred. Null when the activity is not tied to an organization (for example, login and logout events or calls to the Compliance API).

  - `OrgCoworkActWithoutAskingModeEnabled object`

    The "Act without asking" mode in Cowork was enabled for the organization, allowing members to let Claude act without asking for approval.

    - `type: optional "org_cowork_act_without_asking_mode_enabled"`

      default: org_cowork_act_without_asking_mode_enabled

    - `actor: APIActor or UserActor or UnauthenticatedUserActor or 9 more`

      - `APIActor object`

        - `type: optional "api_actor"`

          default: api_actor

        - `api_key_id: string`

        - `ip_address: string`

        - `user_agent: string`

      - `UserActor object`

        - `type: optional "user_actor"`

          default: user_actor

        - `email_address: string`

          format: email

        - `ip_address: string`

        - `user_agent: string`

        - `user_id: string`

      - `UnauthenticatedUserActor object`

        - `type: optional "unauthenticated_user_actor"`

          default: unauthenticated_user_actor

        - `ip_address: string`

        - `user_agent: string`

        - `unauthenticated_email_address: optional string or null`

          format: email

      - `AnthropicActor object`

        - `type: optional "anthropic_actor"`

          default: anthropic_actor

        - `email_address: optional string or null`

          format: email

      - `SystemActor object`

        Automated background processing performed by Anthropic systems, acting
        without a user or customer credential.

        - `type: optional "system_actor"`

          default: system_actor

        - `service: optional string or null`

          Name of the automated process that performed the action, when known.

      - `AgentActor object`

        An agent acting under its own identity rather than a user's.

        - `type: optional "agent_actor"`

          default: agent_actor

        - `agent_id: string`

          The agent's ID, such as "cagt_01HX...".

      - `AdminAPIKeyActor object`

        - `type: optional "admin_api_key_actor"`

          default: admin_api_key_actor

        - `admin_api_key_id: string`

        - `ip_address: string`

        - `user_agent: string`

      - `ServiceAccountActor object`

        - `type: optional "service_account_actor"`

          default: service_account_actor

        - `ip_address: string`

        - `service_account_id: string`

        - `user_agent: string`

      - `ScimDirectorySyncActor object`

        - `type: optional "scim_directory_sync_actor"`

          default: scim_directory_sync_actor

        - `directory_id: string`

        - `workos_event_id: string`

        - `idp_connection_type: optional string or null`

      - `FederatedIdentityActor object`

        A federated external workload authenticated via a verified OIDC token.

        Carries the verified issuer, subject, and audience claims from the
        presented JWT.

        - `type: optional "federated_identity_actor"`

          default: federated_identity_actor

        - `issuer: string`

        - `subject: string`

        - `audience: optional array of string`

        - `ip_address: optional string or null`

        - `user_agent: optional string or null`

      - `FederatedActor object`

        An external identity asserted by a trusted provider — a cloud-provider
        gateway or a customer-registered federation issuer — acting without an
        Anthropic-provisioned account or service account.

        - `type: optional "federated_actor"`

          default: federated_actor

        - `provider: Aws or Azure or Gcp or Oidc`

          - `Aws object`

            Asserting party: the AWS account the organization is bound to.

            - `type: optional "aws"`

              default: aws

            - `account_id: string`

            - `signed_principal: string`

              The AWS-signed ARN of the IAM principal that requested the token.

          - `Azure object`

            Asserting party: the Azure subscription the organization is bound to.

            - `type: optional "azure"`

              default: azure

            - `subscription_id: string`

          - `Gcp object`

            Asserting party: the GCP project the organization is bound to.

            - `type: optional "gcp"`

              default: gcp

            - `project_number: string`

          - `Oidc object`

            Asserting party: a customer-registered OIDC federation issuer.

            - `type: optional "oidc"`

              default: oidc

            - `issuer: optional string or null`

              The federation issuer's URL. Null when the presented credential failed verification.

        - `ip_address: optional string or null`

        - `subject: optional string or null`

          The provider's verified identifier for the caller; its form depends on the provider.

        - `user_agent: optional string or null`

      - `AttestedDeviceActor object`

        An attested mobile device authenticated via Apple App Attest.

        - `type: optional "attested_device_actor"`

          default: attested_device_actor

        - `external_client_id: string`

        - `kid_hash: string`

        - `ip_address: optional string or null`

        - `user_agent: optional string or null`

    - `id: optional string`

      Unique identifier for the activity e.g. 'activity_abcd1234'

    - `created_at: optional string`

      When this activity occurred.

      format: date-time

    - `organization_id: optional string or null`

      Organization ID this activity is associated with

    - `organization_uuid: optional string or null`

      Organization UUID where the activity occurred. Null when the activity is not tied to an organization (for example, login and logout events or calls to the Compliance API).

  - `OrgCoworkAgentDisabled object`

    Organization Cowork Agent was disabled.

    - `type: optional "org_cowork_agent_disabled"`

      default: org_cowork_agent_disabled

    - `actor: APIActor or UserActor or UnauthenticatedUserActor or 9 more`

      - `APIActor object`

        - `type: optional "api_actor"`

          default: api_actor

        - `api_key_id: string`

        - `ip_address: string`

        - `user_agent: string`

      - `UserActor object`

        - `type: optional "user_actor"`

          default: user_actor

        - `email_address: string`

          format: email

        - `ip_address: string`

        - `user_agent: string`

        - `user_id: string`

      - `UnauthenticatedUserActor object`

        - `type: optional "unauthenticated_user_actor"`

          default: unauthenticated_user_actor

        - `ip_address: string`

        - `user_agent: string`

        - `unauthenticated_email_address: optional string or null`

          format: email

      - `AnthropicActor object`

        - `type: optional "anthropic_actor"`

          default: anthropic_actor

        - `email_address: optional string or null`

          format: email

      - `SystemActor object`

        Automated background processing performed by Anthropic systems, acting
        without a user or customer credential.

        - `type: optional "system_actor"`

          default: system_actor

        - `service: optional string or null`

          Name of the automated process that performed the action, when known.

      - `AgentActor object`

        An agent acting under its own identity rather than a user's.

        - `type: optional "agent_actor"`

          default: agent_actor

        - `agent_id: string`

          The agent's ID, such as "cagt_01HX...".

      - `AdminAPIKeyActor object`

        - `type: optional "admin_api_key_actor"`

          default: admin_api_key_actor

        - `admin_api_key_id: string`

        - `ip_address: string`

        - `user_agent: string`

      - `ServiceAccountActor object`

        - `type: optional "service_account_actor"`

          default: service_account_actor

        - `ip_address: string`

        - `service_account_id: string`

        - `user_agent: string`

      - `ScimDirectorySyncActor object`

        - `type: optional "scim_directory_sync_actor"`

          default: scim_directory_sync_actor

        - `directory_id: string`

        - `workos_event_id: string`

        - `idp_connection_type: optional string or null`

      - `FederatedIdentityActor object`

        A federated external workload authenticated via a verified OIDC token.

        Carries the verified issuer, subject, and audience claims from the
        presented JWT.

        - `type: optional "federated_identity_actor"`

          default: federated_identity_actor

        - `issuer: string`

        - `subject: string`

        - `audience: optional array of string`

        - `ip_address: optional string or null`

        - `user_agent: optional string or null`

      - `FederatedActor object`

        An external identity asserted by a trusted provider — a cloud-provider
        gateway or a customer-registered federation issuer — acting without an
        Anthropic-provisioned account or service account.

        - `type: optional "federated_actor"`

          default: federated_actor

        - `provider: Aws or Azure or Gcp or Oidc`

          - `Aws object`

            Asserting party: the AWS account the organization is bound to.

            - `type: optional "aws"`

              default: aws

            - `account_id: string`

            - `signed_principal: string`

              The AWS-signed ARN of the IAM principal that requested the token.

          - `Azure object`

            Asserting party: the Azure subscription the organization is bound to.

            - `type: optional "azure"`

              default: azure

            - `subscription_id: string`

          - `Gcp object`

            Asserting party: the GCP project the organization is bound to.

            - `type: optional "gcp"`

              default: gcp

            - `project_number: string`

          - `Oidc object`

            Asserting party: a customer-registered OIDC federation issuer.

            - `type: optional "oidc"`

              default: oidc

            - `issuer: optional string or null`

              The federation issuer's URL. Null when the presented credential failed verification.

        - `ip_address: optional string or null`

        - `subject: optional string or null`

          The provider's verified identifier for the caller; its form depends on the provider.

        - `user_agent: optional string or null`

      - `AttestedDeviceActor object`

        An attested mobile device authenticated via Apple App Attest.

        - `type: optional "attested_device_actor"`

          default: attested_device_actor

        - `external_client_id: string`

        - `kid_hash: string`

        - `ip_address: optional string or null`

        - `user_agent: optional string or null`

    - `id: optional string`

      Unique identifier for the activity e.g. 'activity_abcd1234'

    - `created_at: optional string`

      When this activity occurred.

      format: date-time

    - `current_value: optional boolean or null`

      Setting value immediately after this change

    - `organization_id: optional string or null`

      Organization ID this activity is associated with

    - `organization_uuid: optional string or null`

      Organization UUID where the activity occurred. Null when the activity is not tied to an organization (for example, login and logout events or calls to the Compliance API).

    - `previous_value: optional boolean or null`

      Setting value immediately before this change

  - `OrgCoworkAgentEnabled object`

    Organization Cowork Agent was enabled.

    - `type: optional "org_cowork_agent_enabled"`

      default: org_cowork_agent_enabled

    - `actor: APIActor or UserActor or UnauthenticatedUserActor or 9 more`

      - `APIActor object`

        - `type: optional "api_actor"`

          default: api_actor

        - `api_key_id: string`

        - `ip_address: string`

        - `user_agent: string`

      - `UserActor object`

        - `type: optional "user_actor"`

          default: user_actor

        - `email_address: string`

          format: email

        - `ip_address: string`

        - `user_agent: string`

        - `user_id: string`

      - `UnauthenticatedUserActor object`

        - `type: optional "unauthenticated_user_actor"`

          default: unauthenticated_user_actor

        - `ip_address: string`

        - `user_agent: string`

        - `unauthenticated_email_address: optional string or null`

          format: email

      - `AnthropicActor object`

        - `type: optional "anthropic_actor"`

          default: anthropic_actor

        - `email_address: optional string or null`

          format: email

      - `SystemActor object`

        Automated background processing performed by Anthropic systems, acting
        without a user or customer credential.

        - `type: optional "system_actor"`

          default: system_actor

        - `service: optional string or null`

          Name of the automated process that performed the action, when known.

      - `AgentActor object`

        An agent acting under its own identity rather than a user's.

        - `type: optional "agent_actor"`

          default: agent_actor

        - `agent_id: string`

          The agent's ID, such as "cagt_01HX...".

      - `AdminAPIKeyActor object`

        - `type: optional "admin_api_key_actor"`

          default: admin_api_key_actor

        - `admin_api_key_id: string`

        - `ip_address: string`

        - `user_agent: string`

      - `ServiceAccountActor object`

        - `type: optional "service_account_actor"`

          default: service_account_actor

        - `ip_address: string`

        - `service_account_id: string`

        - `user_agent: string`

      - `ScimDirectorySyncActor object`

        - `type: optional "scim_directory_sync_actor"`

          default: scim_directory_sync_actor

        - `directory_id: string`

        - `workos_event_id: string`

        - `idp_connection_type: optional string or null`

      - `FederatedIdentityActor object`

        A federated external workload authenticated via a verified OIDC token.

        Carries the verified issuer, subject, and audience claims from the
        presented JWT.

        - `type: optional "federated_identity_actor"`

          default: federated_identity_actor

        - `issuer: string`

        - `subject: string`

        - `audience: optional array of string`

        - `ip_address: optional string or null`

        - `user_agent: optional string or null`

      - `FederatedActor object`

        An external identity asserted by a trusted provider — a cloud-provider
        gateway or a customer-registered federation issuer — acting without an
        Anthropic-provisioned account or service account.

        - `type: optional "federated_actor"`

          default: federated_actor

        - `provider: Aws or Azure or Gcp or Oidc`

          - `Aws object`

            Asserting party: the AWS account the organization is bound to.

            - `type: optional "aws"`

              default: aws

            - `account_id: string`

            - `signed_principal: string`

              The AWS-signed ARN of the IAM principal that requested the token.

          - `Azure object`

            Asserting party: the Azure subscription the organization is bound to.

            - `type: optional "azure"`

              default: azure

            - `subscription_id: string`

          - `Gcp object`

            Asserting party: the GCP project the organization is bound to.

            - `type: optional "gcp"`

              default: gcp

            - `project_number: string`

          - `Oidc object`

            Asserting party: a customer-registered OIDC federation issuer.

            - `type: optional "oidc"`

              default: oidc

            - `issuer: optional string or null`

              The federation issuer's URL. Null when the presented credential failed verification.

        - `ip_address: optional string or null`

        - `subject: optional string or null`

          The provider's verified identifier for the caller; its form depends on the provider.

        - `user_agent: optional string or null`

      - `AttestedDeviceActor object`

        An attested mobile device authenticated via Apple App Attest.

        - `type: optional "attested_device_actor"`

          default: attested_device_actor

        - `external_client_id: string`

        - `kid_hash: string`

        - `ip_address: optional string or null`

        - `user_agent: optional string or null`

    - `id: optional string`

      Unique identifier for the activity e.g. 'activity_abcd1234'

    - `created_at: optional string`

      When this activity occurred.

      format: date-time

    - `current_value: optional boolean or null`

      Setting value immediately after this change

    - `organization_id: optional string or null`

      Organization ID this activity is associated with

    - `organization_uuid: optional string or null`

      Organization UUID where the activity occurred. Null when the activity is not tied to an organization (for example, login and logout events or calls to the Compliance API).

    - `previous_value: optional boolean or null`

      Setting value immediately before this change

  - `OrgCoworkAutoModeDisabled object`

    The "Auto" permission mode in Cowork was disabled for the organization, so members can no longer let Claude approve its own actions after a safety check.

    - `type: optional "org_cowork_auto_mode_disabled"`

      default: org_cowork_auto_mode_disabled

    - `actor: APIActor or UserActor or UnauthenticatedUserActor or 9 more`

      - `APIActor object`

        - `type: optional "api_actor"`

          default: api_actor

        - `api_key_id: string`

        - `ip_address: string`

        - `user_agent: string`

      - `UserActor object`

        - `type: optional "user_actor"`

          default: user_actor

        - `email_address: string`

          format: email

        - `ip_address: string`

        - `user_agent: string`

        - `user_id: string`

      - `UnauthenticatedUserActor object`

        - `type: optional "unauthenticated_user_actor"`

          default: unauthenticated_user_actor

        - `ip_address: string`

        - `user_agent: string`

        - `unauthenticated_email_address: optional string or null`

          format: email

      - `AnthropicActor object`

        - `type: optional "anthropic_actor"`

          default: anthropic_actor

        - `email_address: optional string or null`

          format: email

      - `SystemActor object`

        Automated background processing performed by Anthropic systems, acting
        without a user or customer credential.

        - `type: optional "system_actor"`

          default: system_actor

        - `service: optional string or null`

          Name of the automated process that performed the action, when known.

      - `AgentActor object`

        An agent acting under its own identity rather than a user's.

        - `type: optional "agent_actor"`

          default: agent_actor

        - `agent_id: string`

          The agent's ID, such as "cagt_01HX...".

      - `AdminAPIKeyActor object`

        - `type: optional "admin_api_key_actor"`

          default: admin_api_key_actor

        - `admin_api_key_id: string`

        - `ip_address: string`

        - `user_agent: string`

      - `ServiceAccountActor object`

        - `type: optional "service_account_actor"`

          default: service_account_actor

        - `ip_address: string`

        - `service_account_id: string`

        - `user_agent: string`

      - `ScimDirectorySyncActor object`

        - `type: optional "scim_directory_sync_actor"`

          default: scim_directory_sync_actor

        - `directory_id: string`

        - `workos_event_id: string`

        - `idp_connection_type: optional string or null`

      - `FederatedIdentityActor object`

        A federated external workload authenticated via a verified OIDC token.

        Carries the verified issuer, subject, and audience claims from the
        presented JWT.

        - `type: optional "federated_identity_actor"`

          default: federated_identity_actor

        - `issuer: string`

        - `subject: string`

        - `audience: optional array of string`

        - `ip_address: optional string or null`

        - `user_agent: optional string or null`

      - `FederatedActor object`

        An external identity asserted by a trusted provider — a cloud-provider
        gateway or a customer-registered federation issuer — acting without an
        Anthropic-provisioned account or service account.

        - `type: optional "federated_actor"`

          default: federated_actor

        - `provider: Aws or Azure or Gcp or Oidc`

          - `Aws object`

            Asserting party: the AWS account the organization is bound to.

            - `type: optional "aws"`

              default: aws

            - `account_id: string`

            - `signed_principal: string`

              The AWS-signed ARN of the IAM principal that requested the token.

          - `Azure object`

            Asserting party: the Azure subscription the organization is bound to.

            - `type: optional "azure"`

              default: azure

            - `subscription_id: string`

          - `Gcp object`

            Asserting party: the GCP project the organization is bound to.

            - `type: optional "gcp"`

              default: gcp

            - `project_number: string`

          - `Oidc object`

            Asserting party: a customer-registered OIDC federation issuer.

            - `type: optional "oidc"`

              default: oidc

            - `issuer: optional string or null`

              The federation issuer's URL. Null when the presented credential failed verification.

        - `ip_address: optional string or null`

        - `subject: optional string or null`

          The provider's verified identifier for the caller; its form depends on the provider.

        - `user_agent: optional string or null`

      - `AttestedDeviceActor object`

        An attested mobile device authenticated via Apple App Attest.

        - `type: optional "attested_device_actor"`

          default: attested_device_actor

        - `external_client_id: string`

        - `kid_hash: string`

        - `ip_address: optional string or null`

        - `user_agent: optional string or null`

    - `id: optional string`

      Unique identifier for the activity e.g. 'activity_abcd1234'

    - `created_at: optional string`

      When this activity occurred.

      format: date-time

    - `organization_id: optional string or null`

      Organization ID this activity is associated with

    - `organization_uuid: optional string or null`

      Organization UUID where the activity occurred. Null when the activity is not tied to an organization (for example, login and logout events or calls to the Compliance API).

  - `OrgCoworkAutoModeEnabled object`

    The "Auto" permission mode in Cowork was enabled for the organization, allowing members to let Claude approve its own actions after a safety check.

    - `type: optional "org_cowork_auto_mode_enabled"`

      default: org_cowork_auto_mode_enabled

    - `actor: APIActor or UserActor or UnauthenticatedUserActor or 9 more`

      - `APIActor object`

        - `type: optional "api_actor"`

          default: api_actor

        - `api_key_id: string`

        - `ip_address: string`

        - `user_agent: string`

      - `UserActor object`

        - `type: optional "user_actor"`

          default: user_actor

        - `email_address: string`

          format: email

        - `ip_address: string`

        - `user_agent: string`

        - `user_id: string`

      - `UnauthenticatedUserActor object`

        - `type: optional "unauthenticated_user_actor"`

          default: unauthenticated_user_actor

        - `ip_address: string`

        - `user_agent: string`

        - `unauthenticated_email_address: optional string or null`

          format: email

      - `AnthropicActor object`

        - `type: optional "anthropic_actor"`

          default: anthropic_actor

        - `email_address: optional string or null`

          format: email

      - `SystemActor object`

        Automated background processing performed by Anthropic systems, acting
        without a user or customer credential.

        - `type: optional "system_actor"`

          default: system_actor

        - `service: optional string or null`

          Name of the automated process that performed the action, when known.

      - `AgentActor object`

        An agent acting under its own identity rather than a user's.

        - `type: optional "agent_actor"`

          default: agent_actor

        - `agent_id: string`

          The agent's ID, such as "cagt_01HX...".

      - `AdminAPIKeyActor object`

        - `type: optional "admin_api_key_actor"`

          default: admin_api_key_actor

        - `admin_api_key_id: string`

        - `ip_address: string`

        - `user_agent: string`

      - `ServiceAccountActor object`

        - `type: optional "service_account_actor"`

          default: service_account_actor

        - `ip_address: string`

        - `service_account_id: string`

        - `user_agent: string`

      - `ScimDirectorySyncActor object`

        - `type: optional "scim_directory_sync_actor"`

          default: scim_directory_sync_actor

        - `directory_id: string`

        - `workos_event_id: string`

        - `idp_connection_type: optional string or null`

      - `FederatedIdentityActor object`

        A federated external workload authenticated via a verified OIDC token.

        Carries the verified issuer, subject, and audience claims from the
        presented JWT.

        - `type: optional "federated_identity_actor"`

          default: federated_identity_actor

        - `issuer: string`

        - `subject: string`

        - `audience: optional array of string`

        - `ip_address: optional string or null`

        - `user_agent: optional string or null`

      - `FederatedActor object`

        An external identity asserted by a trusted provider — a cloud-provider
        gateway or a customer-registered federation issuer — acting without an
        Anthropic-provisioned account or service account.

        - `type: optional "federated_actor"`

          default: federated_actor

        - `provider: Aws or Azure or Gcp or Oidc`

          - `Aws object`

            Asserting party: the AWS account the organization is bound to.

            - `type: optional "aws"`

              default: aws

            - `account_id: string`

            - `signed_principal: string`

              The AWS-signed ARN of the IAM principal that requested the token.

          - `Azure object`

            Asserting party: the Azure subscription the organization is bound to.

            - `type: optional "azure"`

              default: azure

            - `subscription_id: string`

          - `Gcp object`

            Asserting party: the GCP project the organization is bound to.

            - `type: optional "gcp"`

              default: gcp

            - `project_number: string`

          - `Oidc object`

            Asserting party: a customer-registered OIDC federation issuer.

            - `type: optional "oidc"`

              default: oidc

            - `issuer: optional string or null`

              The federation issuer's URL. Null when the presented credential failed verification.

        - `ip_address: optional string or null`

        - `subject: optional string or null`

          The provider's verified identifier for the caller; its form depends on the provider.

        - `user_agent: optional string or null`

      - `AttestedDeviceActor object`

        An attested mobile device authenticated via Apple App Attest.

        - `type: optional "attested_device_actor"`

          default: attested_device_actor

        - `external_client_id: string`

        - `kid_hash: string`

        - `ip_address: optional string or null`

        - `user_agent: optional string or null`

    - `id: optional string`

      Unique identifier for the activity e.g. 'activity_abcd1234'

    - `created_at: optional string`

      When this activity occurred.

      format: date-time

    - `organization_id: optional string or null`

      Organization ID this activity is associated with

    - `organization_uuid: optional string or null`

      Organization UUID where the activity occurred. Null when the activity is not tied to an organization (for example, login and logout events or calls to the Compliance API).

  - `OrgCoworkBrowserPaneDisabled object`

    The in-app browser in Cowork was disabled for the organization, so Claude can no longer open or use websites in a browser pane during members' Cowork sessions.

    - `type: optional "org_cowork_browser_pane_disabled"`

      default: org_cowork_browser_pane_disabled

    - `actor: APIActor or UserActor or UnauthenticatedUserActor or 9 more`

      - `APIActor object`

        - `type: optional "api_actor"`

          default: api_actor

        - `api_key_id: string`

        - `ip_address: string`

        - `user_agent: string`

      - `UserActor object`

        - `type: optional "user_actor"`

          default: user_actor

        - `email_address: string`

          format: email

        - `ip_address: string`

        - `user_agent: string`

        - `user_id: string`

      - `UnauthenticatedUserActor object`

        - `type: optional "unauthenticated_user_actor"`

          default: unauthenticated_user_actor

        - `ip_address: string`

        - `user_agent: string`

        - `unauthenticated_email_address: optional string or null`

          format: email

      - `AnthropicActor object`

        - `type: optional "anthropic_actor"`

          default: anthropic_actor

        - `email_address: optional string or null`

          format: email

      - `SystemActor object`

        Automated background processing performed by Anthropic systems, acting
        without a user or customer credential.

        - `type: optional "system_actor"`

          default: system_actor

        - `service: optional string or null`

          Name of the automated process that performed the action, when known.

      - `AgentActor object`

        An agent acting under its own identity rather than a user's.

        - `type: optional "agent_actor"`

          default: agent_actor

        - `agent_id: string`

          The agent's ID, such as "cagt_01HX...".

      - `AdminAPIKeyActor object`

        - `type: optional "admin_api_key_actor"`

          default: admin_api_key_actor

        - `admin_api_key_id: string`

        - `ip_address: string`

        - `user_agent: string`

      - `ServiceAccountActor object`

        - `type: optional "service_account_actor"`

          default: service_account_actor

        - `ip_address: string`

        - `service_account_id: string`

        - `user_agent: string`

      - `ScimDirectorySyncActor object`

        - `type: optional "scim_directory_sync_actor"`

          default: scim_directory_sync_actor

        - `directory_id: string`

        - `workos_event_id: string`

        - `idp_connection_type: optional string or null`

      - `FederatedIdentityActor object`

        A federated external workload authenticated via a verified OIDC token.

        Carries the verified issuer, subject, and audience claims from the
        presented JWT.

        - `type: optional "federated_identity_actor"`

          default: federated_identity_actor

        - `issuer: string`

        - `subject: string`

        - `audience: optional array of string`

        - `ip_address: optional string or null`

        - `user_agent: optional string or null`

      - `FederatedActor object`

        An external identity asserted by a trusted provider — a cloud-provider
        gateway or a customer-registered federation issuer — acting without an
        Anthropic-provisioned account or service account.

        - `type: optional "federated_actor"`

          default: federated_actor

        - `provider: Aws or Azure or Gcp or Oidc`

          - `Aws object`

            Asserting party: the AWS account the organization is bound to.

            - `type: optional "aws"`

              default: aws

            - `account_id: string`

            - `signed_principal: string`

              The AWS-signed ARN of the IAM principal that requested the token.

          - `Azure object`

            Asserting party: the Azure subscription the organization is bound to.

            - `type: optional "azure"`

              default: azure

            - `subscription_id: string`

          - `Gcp object`

            Asserting party: the GCP project the organization is bound to.

            - `type: optional "gcp"`

              default: gcp

            - `project_number: string`

          - `Oidc object`

            Asserting party: a customer-registered OIDC federation issuer.

            - `type: optional "oidc"`

              default: oidc

            - `issuer: optional string or null`

              The federation issuer's URL. Null when the presented credential failed verification.

        - `ip_address: optional string or null`

        - `subject: optional string or null`

          The provider's verified identifier for the caller; its form depends on the provider.

        - `user_agent: optional string or null`

      - `AttestedDeviceActor object`

        An attested mobile device authenticated via Apple App Attest.

        - `type: optional "attested_device_actor"`

          default: attested_device_actor

        - `external_client_id: string`

        - `kid_hash: string`

        - `ip_address: optional string or null`

        - `user_agent: optional string or null`

    - `id: optional string`

      Unique identifier for the activity e.g. 'activity_abcd1234'

    - `created_at: optional string`

      When this activity occurred.

      format: date-time

    - `organization_id: optional string or null`

      Organization ID this activity is associated with

    - `organization_uuid: optional string or null`

      Organization UUID where the activity occurred. Null when the activity is not tied to an organization (for example, login and logout events or calls to the Compliance API).

  - `OrgCoworkBrowserPaneEnabled object`

    The in-app browser in Cowork was enabled for the organization, letting Claude open and use websites in a browser pane during members' Cowork sessions.

    - `type: optional "org_cowork_browser_pane_enabled"`

      default: org_cowork_browser_pane_enabled

    - `actor: APIActor or UserActor or UnauthenticatedUserActor or 9 more`

      - `APIActor object`

        - `type: optional "api_actor"`

          default: api_actor

        - `api_key_id: string`

        - `ip_address: string`

        - `user_agent: string`

      - `UserActor object`

        - `type: optional "user_actor"`

          default: user_actor

        - `email_address: string`

          format: email

        - `ip_address: string`

        - `user_agent: string`

        - `user_id: string`

      - `UnauthenticatedUserActor object`

        - `type: optional "unauthenticated_user_actor"`

          default: unauthenticated_user_actor

        - `ip_address: string`

        - `user_agent: string`

        - `unauthenticated_email_address: optional string or null`

          format: email

      - `AnthropicActor object`

        - `type: optional "anthropic_actor"`

          default: anthropic_actor

        - `email_address: optional string or null`

          format: email

      - `SystemActor object`

        Automated background processing performed by Anthropic systems, acting
        without a user or customer credential.

        - `type: optional "system_actor"`

          default: system_actor

        - `service: optional string or null`

          Name of the automated process that performed the action, when known.

      - `AgentActor object`

        An agent acting under its own identity rather than a user's.

        - `type: optional "agent_actor"`

          default: agent_actor

        - `agent_id: string`

          The agent's ID, such as "cagt_01HX...".

      - `AdminAPIKeyActor object`

        - `type: optional "admin_api_key_actor"`

          default: admin_api_key_actor

        - `admin_api_key_id: string`

        - `ip_address: string`

        - `user_agent: string`

      - `ServiceAccountActor object`

        - `type: optional "service_account_actor"`

          default: service_account_actor

        - `ip_address: string`

        - `service_account_id: string`

        - `user_agent: string`

      - `ScimDirectorySyncActor object`

        - `type: optional "scim_directory_sync_actor"`

          default: scim_directory_sync_actor

        - `directory_id: string`

        - `workos_event_id: string`

        - `idp_connection_type: optional string or null`

      - `FederatedIdentityActor object`

        A federated external workload authenticated via a verified OIDC token.

        Carries the verified issuer, subject, and audience claims from the
        presented JWT.

        - `type: optional "federated_identity_actor"`

          default: federated_identity_actor

        - `issuer: string`

        - `subject: string`

        - `audience: optional array of string`

        - `ip_address: optional string or null`

        - `user_agent: optional string or null`

      - `FederatedActor object`

        An external identity asserted by a trusted provider — a cloud-provider
        gateway or a customer-registered federation issuer — acting without an
        Anthropic-provisioned account or service account.

        - `type: optional "federated_actor"`

          default: federated_actor

        - `provider: Aws or Azure or Gcp or Oidc`

          - `Aws object`

            Asserting party: the AWS account the organization is bound to.

            - `type: optional "aws"`

              default: aws

            - `account_id: string`

            - `signed_principal: string`

              The AWS-signed ARN of the IAM principal that requested the token.

          - `Azure object`

            Asserting party: the Azure subscription the organization is bound to.

            - `type: optional "azure"`

              default: azure

            - `subscription_id: string`

          - `Gcp object`

            Asserting party: the GCP project the organization is bound to.

            - `type: optional "gcp"`

              default: gcp

            - `project_number: string`

          - `Oidc object`

            Asserting party: a customer-registered OIDC federation issuer.

            - `type: optional "oidc"`

              default: oidc

            - `issuer: optional string or null`

              The federation issuer's URL. Null when the presented credential failed verification.

        - `ip_address: optional string or null`

        - `subject: optional string or null`

          The provider's verified identifier for the caller; its form depends on the provider.

        - `user_agent: optional string or null`

      - `AttestedDeviceActor object`

        An attested mobile device authenticated via Apple App Attest.

        - `type: optional "attested_device_actor"`

          default: attested_device_actor

        - `external_client_id: string`

        - `kid_hash: string`

        - `ip_address: optional string or null`

        - `user_agent: optional string or null`

    - `id: optional string`

      Unique identifier for the activity e.g. 'activity_abcd1234'

    - `created_at: optional string`

      When this activity occurred.

      format: date-time

    - `organization_id: optional string or null`

      Organization ID this activity is associated with

    - `organization_uuid: optional string or null`

      Organization UUID where the activity occurred. Null when the activity is not tied to an organization (for example, login and logout events or calls to the Compliance API).

  - `OrgCoworkDisabled object`

    Organization cowork was disabled.

    - `type: optional "org_cowork_disabled"`

      default: org_cowork_disabled

    - `actor: APIActor or UserActor or UnauthenticatedUserActor or 9 more`

      - `APIActor object`

        - `type: optional "api_actor"`

          default: api_actor

        - `api_key_id: string`

        - `ip_address: string`

        - `user_agent: string`

      - `UserActor object`

        - `type: optional "user_actor"`

          default: user_actor

        - `email_address: string`

          format: email

        - `ip_address: string`

        - `user_agent: string`

        - `user_id: string`

      - `UnauthenticatedUserActor object`

        - `type: optional "unauthenticated_user_actor"`

          default: unauthenticated_user_actor

        - `ip_address: string`

        - `user_agent: string`

        - `unauthenticated_email_address: optional string or null`

          format: email

      - `AnthropicActor object`

        - `type: optional "anthropic_actor"`

          default: anthropic_actor

        - `email_address: optional string or null`

          format: email

      - `SystemActor object`

        Automated background processing performed by Anthropic systems, acting
        without a user or customer credential.

        - `type: optional "system_actor"`

          default: system_actor

        - `service: optional string or null`

          Name of the automated process that performed the action, when known.

      - `AgentActor object`

        An agent acting under its own identity rather than a user's.

        - `type: optional "agent_actor"`

          default: agent_actor

        - `agent_id: string`

          The agent's ID, such as "cagt_01HX...".

      - `AdminAPIKeyActor object`

        - `type: optional "admin_api_key_actor"`

          default: admin_api_key_actor

        - `admin_api_key_id: string`

        - `ip_address: string`

        - `user_agent: string`

      - `ServiceAccountActor object`

        - `type: optional "service_account_actor"`

          default: service_account_actor

        - `ip_address: string`

        - `service_account_id: string`

        - `user_agent: string`

      - `ScimDirectorySyncActor object`

        - `type: optional "scim_directory_sync_actor"`

          default: scim_directory_sync_actor

        - `directory_id: string`

        - `workos_event_id: string`

        - `idp_connection_type: optional string or null`

      - `FederatedIdentityActor object`

        A federated external workload authenticated via a verified OIDC token.

        Carries the verified issuer, subject, and audience claims from the
        presented JWT.

        - `type: optional "federated_identity_actor"`

          default: federated_identity_actor

        - `issuer: string`

        - `subject: string`

        - `audience: optional array of string`

        - `ip_address: optional string or null`

        - `user_agent: optional string or null`

      - `FederatedActor object`

        An external identity asserted by a trusted provider — a cloud-provider
        gateway or a customer-registered federation issuer — acting without an
        Anthropic-provisioned account or service account.

        - `type: optional "federated_actor"`

          default: federated_actor

        - `provider: Aws or Azure or Gcp or Oidc`

          - `Aws object`

            Asserting party: the AWS account the organization is bound to.

            - `type: optional "aws"`

              default: aws

            - `account_id: string`

            - `signed_principal: string`

              The AWS-signed ARN of the IAM principal that requested the token.

          - `Azure object`

            Asserting party: the Azure subscription the organization is bound to.

            - `type: optional "azure"`

              default: azure

            - `subscription_id: string`

          - `Gcp object`

            Asserting party: the GCP project the organization is bound to.

            - `type: optional "gcp"`

              default: gcp

            - `project_number: string`

          - `Oidc object`

            Asserting party: a customer-registered OIDC federation issuer.

            - `type: optional "oidc"`

              default: oidc

            - `issuer: optional string or null`

              The federation issuer's URL. Null when the presented credential failed verification.

        - `ip_address: optional string or null`

        - `subject: optional string or null`

          The provider's verified identifier for the caller; its form depends on the provider.

        - `user_agent: optional string or null`

      - `AttestedDeviceActor object`

        An attested mobile device authenticated via Apple App Attest.

        - `type: optional "attested_device_actor"`

          default: attested_device_actor

        - `external_client_id: string`

        - `kid_hash: string`

        - `ip_address: optional string or null`

        - `user_agent: optional string or null`

    - `id: optional string`

      Unique identifier for the activity e.g. 'activity_abcd1234'

    - `created_at: optional string`

      When this activity occurred.

      format: date-time

    - `current_value: optional boolean or null`

      Setting value immediately after this change

    - `organization_id: optional string or null`

      Organization ID this activity is associated with

    - `organization_uuid: optional string or null`

      Organization UUID where the activity occurred. Null when the activity is not tied to an organization (for example, login and logout events or calls to the Compliance API).

    - `previous_value: optional boolean or null`

      Setting value immediately before this change

  - `OrgCoworkEnabled object`

    Organization cowork was enabled.

    - `type: optional "org_cowork_enabled"`

      default: org_cowork_enabled

    - `actor: APIActor or UserActor or UnauthenticatedUserActor or 9 more`

      - `APIActor object`

        - `type: optional "api_actor"`

          default: api_actor

        - `api_key_id: string`

        - `ip_address: string`

        - `user_agent: string`

      - `UserActor object`

        - `type: optional "user_actor"`

          default: user_actor

        - `email_address: string`

          format: email

        - `ip_address: string`

        - `user_agent: string`

        - `user_id: string`

      - `UnauthenticatedUserActor object`

        - `type: optional "unauthenticated_user_actor"`

          default: unauthenticated_user_actor

        - `ip_address: string`

        - `user_agent: string`

        - `unauthenticated_email_address: optional string or null`

          format: email

      - `AnthropicActor object`

        - `type: optional "anthropic_actor"`

          default: anthropic_actor

        - `email_address: optional string or null`

          format: email

      - `SystemActor object`

        Automated background processing performed by Anthropic systems, acting
        without a user or customer credential.

        - `type: optional "system_actor"`

          default: system_actor

        - `service: optional string or null`

          Name of the automated process that performed the action, when known.

      - `AgentActor object`

        An agent acting under its own identity rather than a user's.

        - `type: optional "agent_actor"`

          default: agent_actor

        - `agent_id: string`

          The agent's ID, such as "cagt_01HX...".

      - `AdminAPIKeyActor object`

        - `type: optional "admin_api_key_actor"`

          default: admin_api_key_actor

        - `admin_api_key_id: string`

        - `ip_address: string`

        - `user_agent: string`

      - `ServiceAccountActor object`

        - `type: optional "service_account_actor"`

          default: service_account_actor

        - `ip_address: string`

        - `service_account_id: string`

        - `user_agent: string`

      - `ScimDirectorySyncActor object`

        - `type: optional "scim_directory_sync_actor"`

          default: scim_directory_sync_actor

        - `directory_id: string`

        - `workos_event_id: string`

        - `idp_connection_type: optional string or null`

      - `FederatedIdentityActor object`

        A federated external workload authenticated via a verified OIDC token.

        Carries the verified issuer, subject, and audience claims from the
        presented JWT.

        - `type: optional "federated_identity_actor"`

          default: federated_identity_actor

        - `issuer: string`

        - `subject: string`

        - `audience: optional array of string`

        - `ip_address: optional string or null`

        - `user_agent: optional string or null`

      - `FederatedActor object`

        An external identity asserted by a trusted provider — a cloud-provider
        gateway or a customer-registered federation issuer — acting without an
        Anthropic-provisioned account or service account.

        - `type: optional "federated_actor"`

          default: federated_actor

        - `provider: Aws or Azure or Gcp or Oidc`

          - `Aws object`

            Asserting party: the AWS account the organization is bound to.

            - `type: optional "aws"`

              default: aws

            - `account_id: string`

            - `signed_principal: string`

              The AWS-signed ARN of the IAM principal that requested the token.

          - `Azure object`

            Asserting party: the Azure subscription the organization is bound to.

            - `type: optional "azure"`

              default: azure

            - `subscription_id: string`

          - `Gcp object`

            Asserting party: the GCP project the organization is bound to.

            - `type: optional "gcp"`

              default: gcp

            - `project_number: string`

          - `Oidc object`

            Asserting party: a customer-registered OIDC federation issuer.

            - `type: optional "oidc"`

              default: oidc

            - `issuer: optional string or null`

              The federation issuer's URL. Null when the presented credential failed verification.

        - `ip_address: optional string or null`

        - `subject: optional string or null`

          The provider's verified identifier for the caller; its form depends on the provider.

        - `user_agent: optional string or null`

      - `AttestedDeviceActor object`

        An attested mobile device authenticated via Apple App Attest.

        - `type: optional "attested_device_actor"`

          default: attested_device_actor

        - `external_client_id: string`

        - `kid_hash: string`

        - `ip_address: optional string or null`

        - `user_agent: optional string or null`

    - `id: optional string`

      Unique identifier for the activity e.g. 'activity_abcd1234'

    - `created_at: optional string`

      When this activity occurred.

      format: date-time

    - `current_value: optional boolean or null`

      Setting value immediately after this change

    - `organization_id: optional string or null`

      Organization ID this activity is associated with

    - `organization_uuid: optional string or null`

      Organization UUID where the activity occurred. Null when the activity is not tied to an organization (for example, login and logout events or calls to the Compliance API).

    - `previous_value: optional boolean or null`

      Setting value immediately before this change

  - `OrgCoworkMcpAlwaysAllowDisabled object`

    The "Always allow" option for connector tools in Cowork was disabled for the organization, so each use of a connector tool that can make changes requires approval. Read-only connector tools are not affected by this setting.

    - `type: optional "org_cowork_mcp_always_allow_disabled"`

      default: org_cowork_mcp_always_allow_disabled

    - `actor: APIActor or UserActor or UnauthenticatedUserActor or 9 more`

      - `APIActor object`

        - `type: optional "api_actor"`

          default: api_actor

        - `api_key_id: string`

        - `ip_address: string`

        - `user_agent: string`

      - `UserActor object`

        - `type: optional "user_actor"`

          default: user_actor

        - `email_address: string`

          format: email

        - `ip_address: string`

        - `user_agent: string`

        - `user_id: string`

      - `UnauthenticatedUserActor object`

        - `type: optional "unauthenticated_user_actor"`

          default: unauthenticated_user_actor

        - `ip_address: string`

        - `user_agent: string`

        - `unauthenticated_email_address: optional string or null`

          format: email

      - `AnthropicActor object`

        - `type: optional "anthropic_actor"`

          default: anthropic_actor

        - `email_address: optional string or null`

          format: email

      - `SystemActor object`

        Automated background processing performed by Anthropic systems, acting
        without a user or customer credential.

        - `type: optional "system_actor"`

          default: system_actor

        - `service: optional string or null`

          Name of the automated process that performed the action, when known.

      - `AgentActor object`

        An agent acting under its own identity rather than a user's.

        - `type: optional "agent_actor"`

          default: agent_actor

        - `agent_id: string`

          The agent's ID, such as "cagt_01HX...".

      - `AdminAPIKeyActor object`

        - `type: optional "admin_api_key_actor"`

          default: admin_api_key_actor

        - `admin_api_key_id: string`

        - `ip_address: string`

        - `user_agent: string`

      - `ServiceAccountActor object`

        - `type: optional "service_account_actor"`

          default: service_account_actor

        - `ip_address: string`

        - `service_account_id: string`

        - `user_agent: string`

      - `ScimDirectorySyncActor object`

        - `type: optional "scim_directory_sync_actor"`

          default: scim_directory_sync_actor

        - `directory_id: string`

        - `workos_event_id: string`

        - `idp_connection_type: optional string or null`

      - `FederatedIdentityActor object`

        A federated external workload authenticated via a verified OIDC token.

        Carries the verified issuer, subject, and audience claims from the
        presented JWT.

        - `type: optional "federated_identity_actor"`

          default: federated_identity_actor

        - `issuer: string`

        - `subject: string`

        - `audience: optional array of string`

        - `ip_address: optional string or null`

        - `user_agent: optional string or null`

      - `FederatedActor object`

        An external identity asserted by a trusted provider — a cloud-provider
        gateway or a customer-registered federation issuer — acting without an
        Anthropic-provisioned account or service account.

        - `type: optional "federated_actor"`

          default: federated_actor

        - `provider: Aws or Azure or Gcp or Oidc`

          - `Aws object`

            Asserting party: the AWS account the organization is bound to.

            - `type: optional "aws"`

              default: aws

            - `account_id: string`

            - `signed_principal: string`

              The AWS-signed ARN of the IAM principal that requested the token.

          - `Azure object`

            Asserting party: the Azure subscription the organization is bound to.

            - `type: optional "azure"`

              default: azure

            - `subscription_id: string`

          - `Gcp object`

            Asserting party: the GCP project the organization is bound to.

            - `type: optional "gcp"`

              default: gcp

            - `project_number: string`

          - `Oidc object`

            Asserting party: a customer-registered OIDC federation issuer.

            - `type: optional "oidc"`

              default: oidc

            - `issuer: optional string or null`

              The federation issuer's URL. Null when the presented credential failed verification.

        - `ip_address: optional string or null`

        - `subject: optional string or null`

          The provider's verified identifier for the caller; its form depends on the provider.

        - `user_agent: optional string or null`

      - `AttestedDeviceActor object`

        An attested mobile device authenticated via Apple App Attest.

        - `type: optional "attested_device_actor"`

          default: attested_device_actor

        - `external_client_id: string`

        - `kid_hash: string`

        - `ip_address: optional string or null`

        - `user_agent: optional string or null`

    - `id: optional string`

      Unique identifier for the activity e.g. 'activity_abcd1234'

    - `created_at: optional string`

      When this activity occurred.

      format: date-time

    - `organization_id: optional string or null`

      Organization ID this activity is associated with

    - `organization_uuid: optional string or null`

      Organization UUID where the activity occurred. Null when the activity is not tied to an organization (for example, login and logout events or calls to the Compliance API).

  - `OrgCoworkMcpAlwaysAllowEnabled object`

    The "Always allow" option for connector tools in Cowork was enabled for the organization, letting members approve a connector tool that can make changes once and allow its later uses automatically. Read-only connector tools are not affected by this setting.

    - `type: optional "org_cowork_mcp_always_allow_enabled"`

      default: org_cowork_mcp_always_allow_enabled

    - `actor: APIActor or UserActor or UnauthenticatedUserActor or 9 more`

      - `APIActor object`

        - `type: optional "api_actor"`

          default: api_actor

        - `api_key_id: string`

        - `ip_address: string`

        - `user_agent: string`

      - `UserActor object`

        - `type: optional "user_actor"`

          default: user_actor

        - `email_address: string`

          format: email

        - `ip_address: string`

        - `user_agent: string`

        - `user_id: string`

      - `UnauthenticatedUserActor object`

        - `type: optional "unauthenticated_user_actor"`

          default: unauthenticated_user_actor

        - `ip_address: string`

        - `user_agent: string`

        - `unauthenticated_email_address: optional string or null`

          format: email

      - `AnthropicActor object`

        - `type: optional "anthropic_actor"`

          default: anthropic_actor

        - `email_address: optional string or null`

          format: email

      - `SystemActor object`

        Automated background processing performed by Anthropic systems, acting
        without a user or customer credential.

        - `type: optional "system_actor"`

          default: system_actor

        - `service: optional string or null`

          Name of the automated process that performed the action, when known.

      - `AgentActor object`

        An agent acting under its own identity rather than a user's.

        - `type: optional "agent_actor"`

          default: agent_actor

        - `agent_id: string`

          The agent's ID, such as "cagt_01HX...".

      - `AdminAPIKeyActor object`

        - `type: optional "admin_api_key_actor"`

          default: admin_api_key_actor

        - `admin_api_key_id: string`

        - `ip_address: string`

        - `user_agent: string`

      - `ServiceAccountActor object`

        - `type: optional "service_account_actor"`

          default: service_account_actor

        - `ip_address: string`

        - `service_account_id: string`

        - `user_agent: string`

      - `ScimDirectorySyncActor object`

        - `type: optional "scim_directory_sync_actor"`

          default: scim_directory_sync_actor

        - `directory_id: string`

        - `workos_event_id: string`

        - `idp_connection_type: optional string or null`

      - `FederatedIdentityActor object`

        A federated external workload authenticated via a verified OIDC token.

        Carries the verified issuer, subject, and audience claims from the
        presented JWT.

        - `type: optional "federated_identity_actor"`

          default: federated_identity_actor

        - `issuer: string`

        - `subject: string`

        - `audience: optional array of string`

        - `ip_address: optional string or null`

        - `user_agent: optional string or null`

      - `FederatedActor object`

        An external identity asserted by a trusted provider — a cloud-provider
        gateway or a customer-registered federation issuer — acting without an
        Anthropic-provisioned account or service account.

        - `type: optional "federated_actor"`

          default: federated_actor

        - `provider: Aws or Azure or Gcp or Oidc`

          - `Aws object`

            Asserting party: the AWS account the organization is bound to.

            - `type: optional "aws"`

              default: aws

            - `account_id: string`

            - `signed_principal: string`

              The AWS-signed ARN of the IAM principal that requested the token.

          - `Azure object`

            Asserting party: the Azure subscription the organization is bound to.

            - `type: optional "azure"`

              default: azure

            - `subscription_id: string`

          - `Gcp object`

            Asserting party: the GCP project the organization is bound to.

            - `type: optional "gcp"`

              default: gcp

            - `project_number: string`

          - `Oidc object`

            Asserting party: a customer-registered OIDC federation issuer.

            - `type: optional "oidc"`

              default: oidc

            - `issuer: optional string or null`

              The federation issuer's URL. Null when the presented credential failed verification.

        - `ip_address: optional string or null`

        - `subject: optional string or null`

          The provider's verified identifier for the caller; its form depends on the provider.

        - `user_agent: optional string or null`

      - `AttestedDeviceActor object`

        An attested mobile device authenticated via Apple App Attest.

        - `type: optional "attested_device_actor"`

          default: attested_device_actor

        - `external_client_id: string`

        - `kid_hash: string`

        - `ip_address: optional string or null`

        - `user_agent: optional string or null`

    - `id: optional string`

      Unique identifier for the activity e.g. 'activity_abcd1234'

    - `created_at: optional string`

      When this activity occurred.

      format: date-time

    - `organization_id: optional string or null`

      Organization ID this activity is associated with

    - `organization_uuid: optional string or null`

      Organization UUID where the activity occurred. Null when the activity is not tied to an organization (for example, login and logout events or calls to the Compliance API).

  - `OrgCoworkOtlpSettingsUpdated object`

    The organization's Cowork OpenTelemetry monitoring export settings were updated.

    - `type: optional "org_cowork_otlp_settings_updated"`

      default: org_cowork_otlp_settings_updated

    - `actor: APIActor or UserActor or UnauthenticatedUserActor or 9 more`

      - `APIActor object`

        - `type: optional "api_actor"`

          default: api_actor

        - `api_key_id: string`

        - `ip_address: string`

        - `user_agent: string`

      - `UserActor object`

        - `type: optional "user_actor"`

          default: user_actor

        - `email_address: string`

          format: email

        - `ip_address: string`

        - `user_agent: string`

        - `user_id: string`

      - `UnauthenticatedUserActor object`

        - `type: optional "unauthenticated_user_actor"`

          default: unauthenticated_user_actor

        - `ip_address: string`

        - `user_agent: string`

        - `unauthenticated_email_address: optional string or null`

          format: email

      - `AnthropicActor object`

        - `type: optional "anthropic_actor"`

          default: anthropic_actor

        - `email_address: optional string or null`

          format: email

      - `SystemActor object`

        Automated background processing performed by Anthropic systems, acting
        without a user or customer credential.

        - `type: optional "system_actor"`

          default: system_actor

        - `service: optional string or null`

          Name of the automated process that performed the action, when known.

      - `AgentActor object`

        An agent acting under its own identity rather than a user's.

        - `type: optional "agent_actor"`

          default: agent_actor

        - `agent_id: string`

          The agent's ID, such as "cagt_01HX...".

      - `AdminAPIKeyActor object`

        - `type: optional "admin_api_key_actor"`

          default: admin_api_key_actor

        - `admin_api_key_id: string`

        - `ip_address: string`

        - `user_agent: string`

      - `ServiceAccountActor object`

        - `type: optional "service_account_actor"`

          default: service_account_actor

        - `ip_address: string`

        - `service_account_id: string`

        - `user_agent: string`

      - `ScimDirectorySyncActor object`

        - `type: optional "scim_directory_sync_actor"`

          default: scim_directory_sync_actor

        - `directory_id: string`

        - `workos_event_id: string`

        - `idp_connection_type: optional string or null`

      - `FederatedIdentityActor object`

        A federated external workload authenticated via a verified OIDC token.

        Carries the verified issuer, subject, and audience claims from the
        presented JWT.

        - `type: optional "federated_identity_actor"`

          default: federated_identity_actor

        - `issuer: string`

        - `subject: string`

        - `audience: optional array of string`

        - `ip_address: optional string or null`

        - `user_agent: optional string or null`

      - `FederatedActor object`

        An external identity asserted by a trusted provider — a cloud-provider
        gateway or a customer-registered federation issuer — acting without an
        Anthropic-provisioned account or service account.

        - `type: optional "federated_actor"`

          default: federated_actor

        - `provider: Aws or Azure or Gcp or Oidc`

          - `Aws object`

            Asserting party: the AWS account the organization is bound to.

            - `type: optional "aws"`

              default: aws

            - `account_id: string`

            - `signed_principal: string`

              The AWS-signed ARN of the IAM principal that requested the token.

          - `Azure object`

            Asserting party: the Azure subscription the organization is bound to.

            - `type: optional "azure"`

              default: azure

            - `subscription_id: string`

          - `Gcp object`

            Asserting party: the GCP project the organization is bound to.

            - `type: optional "gcp"`

              default: gcp

            - `project_number: string`

          - `Oidc object`

            Asserting party: a customer-registered OIDC federation issuer.

            - `type: optional "oidc"`

              default: oidc

            - `issuer: optional string or null`

              The federation issuer's URL. Null when the presented credential failed verification.

        - `ip_address: optional string or null`

        - `subject: optional string or null`

          The provider's verified identifier for the caller; its form depends on the provider.

        - `user_agent: optional string or null`

      - `AttestedDeviceActor object`

        An attested mobile device authenticated via Apple App Attest.

        - `type: optional "attested_device_actor"`

          default: attested_device_actor

        - `external_client_id: string`

        - `kid_hash: string`

        - `ip_address: optional string or null`

        - `user_agent: optional string or null`

    - `id: optional string`

      Unique identifier for the activity e.g. 'activity_abcd1234'

    - `created_at: optional string`

      When this activity occurred.

      format: date-time

    - `new_otlp_content_capture: optional array of string or null`

      The organization's content-capture settings after the change, as a sorted list of category names. An empty list means content capture is explicitly turned off. Null if the settings are not set or were not modified by this update.

    - `new_otlp_endpoint: optional string or null`

      The OpenTelemetry export endpoint after the change, recorded as its scheme, host and port only (for example, `https://collector.example.com:4318`); the path, query string, user name and password are not recorded. An endpoint entered as only a host and port, without a scheme, is recorded as entered. An empty string means the endpoint was cleared. `<unparseable-url>` means the endpoint was entered in some other form, such as text that is not a URL or a URL whose port is not a number. The previous and new values can be the same even though the endpoint changed, for example when only its path changed. Null if the endpoint is unset or was not itself modified by this update.

    - `new_otlp_protocol: optional string or null`

      The OpenTelemetry export protocol after the change. Null if the protocol is unset or was not itself modified by this update.

    - `new_otlp_resource_attributes: optional string or null`

      The OpenTelemetry resource attributes after the change. `<redacted>` means the attributes were set and their value is not recorded. An empty string means the attributes were cleared. The previous and new values can both be `<redacted>` even though the attributes changed. Null if the attributes are unset or were not themselves modified by this update.

    - `organization_id: optional string or null`

      Organization ID this activity is associated with

    - `organization_uuid: optional string or null`

      Organization UUID where the activity occurred. Null when the activity is not tied to an organization (for example, login and logout events or calls to the Compliance API).

    - `otlp_headers_change: optional "cleared" or "set" or "unspecified" or null`

      Whether the OpenTelemetry export headers were set or cleared. 'set' is recorded for any non-empty submission, including resubmission of an unchanged value. Header values are never included.

      - `"cleared"`

      - `"set"`

      - `"unspecified"`

    - `previous_otlp_content_capture: optional array of string or null`

      The organization's content-capture settings before the change, as a sorted list of category names. An empty list means content capture is explicitly turned off. Null if the settings were not previously set or were not modified by this update.

    - `previous_otlp_endpoint: optional string or null`

      The OpenTelemetry export endpoint before the change, recorded as its scheme, host and port only (for example, `https://collector.example.com:4318`); the path, query string, user name and password are not recorded. An endpoint entered as only a host and port, without a scheme, is recorded as entered. An empty string means the endpoint had been cleared. `<unparseable-url>` means the endpoint was entered in some other form, such as text that is not a URL or a URL whose port is not a number. `<redacted>` means the endpoint was set and its value is not recorded. `<unavailable>` means that whether the endpoint was set is not recorded. The previous and new values can be the same even though the endpoint changed, for example when only its path changed. Null if the endpoint was previously unset or was not itself modified by this update.

    - `previous_otlp_protocol: optional string or null`

      The OpenTelemetry export protocol before the change. Null if the protocol was previously unset or was not itself modified by this update.

    - `previous_otlp_resource_attributes: optional string or null`

      The OpenTelemetry resource attributes before the change. `<redacted>` means the attributes were set and their value is not recorded. An empty string means the attributes had been cleared. `<unavailable>` means that whether the attributes were set is not recorded. The previous and new values can both be `<redacted>` even though the attributes changed. Null if the attributes were previously unset or were not themselves modified by this update.

  - `OrgCoworkRemoteDisabled object`

    Running Cowork in the cloud was disabled for the organization, so members can no longer run Cowork sessions in Anthropic-hosted remote environments.

    - `type: optional "org_cowork_remote_disabled"`

      default: org_cowork_remote_disabled

    - `actor: APIActor or UserActor or UnauthenticatedUserActor or 9 more`

      - `APIActor object`

        - `type: optional "api_actor"`

          default: api_actor

        - `api_key_id: string`

        - `ip_address: string`

        - `user_agent: string`

      - `UserActor object`

        - `type: optional "user_actor"`

          default: user_actor

        - `email_address: string`

          format: email

        - `ip_address: string`

        - `user_agent: string`

        - `user_id: string`

      - `UnauthenticatedUserActor object`

        - `type: optional "unauthenticated_user_actor"`

          default: unauthenticated_user_actor

        - `ip_address: string`

        - `user_agent: string`

        - `unauthenticated_email_address: optional string or null`

          format: email

      - `AnthropicActor object`

        - `type: optional "anthropic_actor"`

          default: anthropic_actor

        - `email_address: optional string or null`

          format: email

      - `SystemActor object`

        Automated background processing performed by Anthropic systems, acting
        without a user or customer credential.

        - `type: optional "system_actor"`

          default: system_actor

        - `service: optional string or null`

          Name of the automated process that performed the action, when known.

      - `AgentActor object`

        An agent acting under its own identity rather than a user's.

        - `type: optional "agent_actor"`

          default: agent_actor

        - `agent_id: string`

          The agent's ID, such as "cagt_01HX...".

      - `AdminAPIKeyActor object`

        - `type: optional "admin_api_key_actor"`

          default: admin_api_key_actor

        - `admin_api_key_id: string`

        - `ip_address: string`

        - `user_agent: string`

      - `ServiceAccountActor object`

        - `type: optional "service_account_actor"`

          default: service_account_actor

        - `ip_address: string`

        - `service_account_id: string`

        - `user_agent: string`

      - `ScimDirectorySyncActor object`

        - `type: optional "scim_directory_sync_actor"`

          default: scim_directory_sync_actor

        - `directory_id: string`

        - `workos_event_id: string`

        - `idp_connection_type: optional string or null`

      - `FederatedIdentityActor object`

        A federated external workload authenticated via a verified OIDC token.

        Carries the verified issuer, subject, and audience claims from the
        presented JWT.

        - `type: optional "federated_identity_actor"`

          default: federated_identity_actor

        - `issuer: string`

        - `subject: string`

        - `audience: optional array of string`

        - `ip_address: optional string or null`

        - `user_agent: optional string or null`

      - `FederatedActor object`

        An external identity asserted by a trusted provider — a cloud-provider
        gateway or a customer-registered federation issuer — acting without an
        Anthropic-provisioned account or service account.

        - `type: optional "federated_actor"`

          default: federated_actor

        - `provider: Aws or Azure or Gcp or Oidc`

          - `Aws object`

            Asserting party: the AWS account the organization is bound to.

            - `type: optional "aws"`

              default: aws

            - `account_id: string`

            - `signed_principal: string`

              The AWS-signed ARN of the IAM principal that requested the token.

          - `Azure object`

            Asserting party: the Azure subscription the organization is bound to.

            - `type: optional "azure"`

              default: azure

            - `subscription_id: string`

          - `Gcp object`

            Asserting party: the GCP project the organization is bound to.

            - `type: optional "gcp"`

              default: gcp

            - `project_number: string`

          - `Oidc object`

            Asserting party: a customer-registered OIDC federation issuer.

            - `type: optional "oidc"`

              default: oidc

            - `issuer: optional string or null`

              The federation issuer's URL. Null when the presented credential failed verification.

        - `ip_address: optional string or null`

        - `subject: optional string or null`

          The provider's verified identifier for the caller; its form depends on the provider.

        - `user_agent: optional string or null`

      - `AttestedDeviceActor object`

        An attested mobile device authenticated via Apple App Attest.

        - `type: optional "attested_device_actor"`

          default: attested_device_actor

        - `external_client_id: string`

        - `kid_hash: string`

        - `ip_address: optional string or null`

        - `user_agent: optional string or null`

    - `id: optional string`

      Unique identifier for the activity e.g. 'activity_abcd1234'

    - `created_at: optional string`

      When this activity occurred.

      format: date-time

    - `organization_id: optional string or null`

      Organization ID this activity is associated with

    - `organization_uuid: optional string or null`

      Organization UUID where the activity occurred. Null when the activity is not tied to an organization (for example, login and logout events or calls to the Compliance API).

  - `OrgCoworkRemoteEnabled object`

    Running Cowork in the cloud was enabled for the organization, allowing members to run Cowork sessions in Anthropic-hosted remote environments.

    - `type: optional "org_cowork_remote_enabled"`

      default: org_cowork_remote_enabled

    - `actor: APIActor or UserActor or UnauthenticatedUserActor or 9 more`

      - `APIActor object`

        - `type: optional "api_actor"`

          default: api_actor

        - `api_key_id: string`

        - `ip_address: string`

        - `user_agent: string`

      - `UserActor object`

        - `type: optional "user_actor"`

          default: user_actor

        - `email_address: string`

          format: email

        - `ip_address: string`

        - `user_agent: string`

        - `user_id: string`

      - `UnauthenticatedUserActor object`

        - `type: optional "unauthenticated_user_actor"`

          default: unauthenticated_user_actor

        - `ip_address: string`

        - `user_agent: string`

        - `unauthenticated_email_address: optional string or null`

          format: email

      - `AnthropicActor object`

        - `type: optional "anthropic_actor"`

          default: anthropic_actor

        - `email_address: optional string or null`

          format: email

      - `SystemActor object`

        Automated background processing performed by Anthropic systems, acting
        without a user or customer credential.

        - `type: optional "system_actor"`

          default: system_actor

        - `service: optional string or null`

          Name of the automated process that performed the action, when known.

      - `AgentActor object`

        An agent acting under its own identity rather than a user's.

        - `type: optional "agent_actor"`

          default: agent_actor

        - `agent_id: string`

          The agent's ID, such as "cagt_01HX...".

      - `AdminAPIKeyActor object`

        - `type: optional "admin_api_key_actor"`

          default: admin_api_key_actor

        - `admin_api_key_id: string`

        - `ip_address: string`

        - `user_agent: string`

      - `ServiceAccountActor object`

        - `type: optional "service_account_actor"`

          default: service_account_actor

        - `ip_address: string`

        - `service_account_id: string`

        - `user_agent: string`

      - `ScimDirectorySyncActor object`

        - `type: optional "scim_directory_sync_actor"`

          default: scim_directory_sync_actor

        - `directory_id: string`

        - `workos_event_id: string`

        - `idp_connection_type: optional string or null`

      - `FederatedIdentityActor object`

        A federated external workload authenticated via a verified OIDC token.

        Carries the verified issuer, subject, and audience claims from the
        presented JWT.

        - `type: optional "federated_identity_actor"`

          default: federated_identity_actor

        - `issuer: string`

        - `subject: string`

        - `audience: optional array of string`

        - `ip_address: optional string or null`

        - `user_agent: optional string or null`

      - `FederatedActor object`

        An external identity asserted by a trusted provider — a cloud-provider
        gateway or a customer-registered federation issuer — acting without an
        Anthropic-provisioned account or service account.

        - `type: optional "federated_actor"`

          default: federated_actor

        - `provider: Aws or Azure or Gcp or Oidc`

          - `Aws object`

            Asserting party: the AWS account the organization is bound to.

            - `type: optional "aws"`

              default: aws

            - `account_id: string`

            - `signed_principal: string`

              The AWS-signed ARN of the IAM principal that requested the token.

          - `Azure object`

            Asserting party: the Azure subscription the organization is bound to.

            - `type: optional "azure"`

              default: azure

            - `subscription_id: string`

          - `Gcp object`

            Asserting party: the GCP project the organization is bound to.

            - `type: optional "gcp"`

              default: gcp

            - `project_number: string`

          - `Oidc object`

            Asserting party: a customer-registered OIDC federation issuer.

            - `type: optional "oidc"`

              default: oidc

            - `issuer: optional string or null`

              The federation issuer's URL. Null when the presented credential failed verification.

        - `ip_address: optional string or null`

        - `subject: optional string or null`

          The provider's verified identifier for the caller; its form depends on the provider.

        - `user_agent: optional string or null`

      - `AttestedDeviceActor object`

        An attested mobile device authenticated via Apple App Attest.

        - `type: optional "attested_device_actor"`

          default: attested_device_actor

        - `external_client_id: string`

        - `kid_hash: string`

        - `ip_address: optional string or null`

        - `user_agent: optional string or null`

    - `id: optional string`

      Unique identifier for the activity e.g. 'activity_abcd1234'

    - `created_at: optional string`

      When this activity occurred.

      format: date-time

    - `organization_id: optional string or null`

      Organization ID this activity is associated with

    - `organization_uuid: optional string or null`

      Organization UUID where the activity occurred. Null when the activity is not tied to an organization (for example, login and logout events or calls to the Compliance API).

  - `OrgCreationBlocked object`

    Organization creation was blocked.

    - `type: optional "org_creation_blocked"`

      default: org_creation_blocked

    - `actor: APIActor or UserActor or UnauthenticatedUserActor or 9 more`

      - `APIActor object`

        - `type: optional "api_actor"`

          default: api_actor

        - `api_key_id: string`

        - `ip_address: string`

        - `user_agent: string`

      - `UserActor object`

        - `type: optional "user_actor"`

          default: user_actor

        - `email_address: string`

          format: email

        - `ip_address: string`

        - `user_agent: string`

        - `user_id: string`

      - `UnauthenticatedUserActor object`

        - `type: optional "unauthenticated_user_actor"`

          default: unauthenticated_user_actor

        - `ip_address: string`

        - `user_agent: string`

        - `unauthenticated_email_address: optional string or null`

          format: email

      - `AnthropicActor object`

        - `type: optional "anthropic_actor"`

          default: anthropic_actor

        - `email_address: optional string or null`

          format: email

      - `SystemActor object`

        Automated background processing performed by Anthropic systems, acting
        without a user or customer credential.

        - `type: optional "system_actor"`

          default: system_actor

        - `service: optional string or null`

          Name of the automated process that performed the action, when known.

      - `AgentActor object`

        An agent acting under its own identity rather than a user's.

        - `type: optional "agent_actor"`

          default: agent_actor

        - `agent_id: string`

          The agent's ID, such as "cagt_01HX...".

      - `AdminAPIKeyActor object`

        - `type: optional "admin_api_key_actor"`

          default: admin_api_key_actor

        - `admin_api_key_id: string`

        - `ip_address: string`

        - `user_agent: string`

      - `ServiceAccountActor object`

        - `type: optional "service_account_actor"`

          default: service_account_actor

        - `ip_address: string`

        - `service_account_id: string`

        - `user_agent: string`

      - `ScimDirectorySyncActor object`

        - `type: optional "scim_directory_sync_actor"`

          default: scim_directory_sync_actor

        - `directory_id: string`

        - `workos_event_id: string`

        - `idp_connection_type: optional string or null`

      - `FederatedIdentityActor object`

        A federated external workload authenticated via a verified OIDC token.

        Carries the verified issuer, subject, and audience claims from the
        presented JWT.

        - `type: optional "federated_identity_actor"`

          default: federated_identity_actor

        - `issuer: string`

        - `subject: string`

        - `audience: optional array of string`

        - `ip_address: optional string or null`

        - `user_agent: optional string or null`

      - `FederatedActor object`

        An external identity asserted by a trusted provider — a cloud-provider
        gateway or a customer-registered federation issuer — acting without an
        Anthropic-provisioned account or service account.

        - `type: optional "federated_actor"`

          default: federated_actor

        - `provider: Aws or Azure or Gcp or Oidc`

          - `Aws object`

            Asserting party: the AWS account the organization is bound to.

            - `type: optional "aws"`

              default: aws

            - `account_id: string`

            - `signed_principal: string`

              The AWS-signed ARN of the IAM principal that requested the token.

          - `Azure object`

            Asserting party: the Azure subscription the organization is bound to.

            - `type: optional "azure"`

              default: azure

            - `subscription_id: string`

          - `Gcp object`

            Asserting party: the GCP project the organization is bound to.

            - `type: optional "gcp"`

              default: gcp

            - `project_number: string`

          - `Oidc object`

            Asserting party: a customer-registered OIDC federation issuer.

            - `type: optional "oidc"`

              default: oidc

            - `issuer: optional string or null`

              The federation issuer's URL. Null when the presented credential failed verification.

        - `ip_address: optional string or null`

        - `subject: optional string or null`

          The provider's verified identifier for the caller; its form depends on the provider.

        - `user_agent: optional string or null`

      - `AttestedDeviceActor object`

        An attested mobile device authenticated via Apple App Attest.

        - `type: optional "attested_device_actor"`

          default: attested_device_actor

        - `external_client_id: string`

        - `kid_hash: string`

        - `ip_address: optional string or null`

        - `user_agent: optional string or null`

    - `id: optional string`

      Unique identifier for the activity e.g. 'activity_abcd1234'

    - `created_at: optional string`

      When this activity occurred.

      format: date-time

    - `organization_id: optional string or null`

      Organization ID this activity is associated with

    - `organization_uuid: optional string or null`

      Organization UUID where the activity occurred. Null when the activity is not tied to an organization (for example, login and logout events or calls to the Compliance API).

    - `reason: optional string or null`

      "blocked" when the organization started preventing users with an email address at one of its verified domains from creating new organizations, "unblocked" when it stopped.

  - `OrgDataExportAccessed object`

    Organization data export file was accessed/downloaded via signed URL.

    - `type: optional "org_data_export_accessed"`

      default: org_data_export_accessed

    - `actor: APIActor or UserActor or UnauthenticatedUserActor or 9 more`

      - `APIActor object`

        - `type: optional "api_actor"`

          default: api_actor

        - `api_key_id: string`

        - `ip_address: string`

        - `user_agent: string`

      - `UserActor object`

        - `type: optional "user_actor"`

          default: user_actor

        - `email_address: string`

          format: email

        - `ip_address: string`

        - `user_agent: string`

        - `user_id: string`

      - `UnauthenticatedUserActor object`

        - `type: optional "unauthenticated_user_actor"`

          default: unauthenticated_user_actor

        - `ip_address: string`

        - `user_agent: string`

        - `unauthenticated_email_address: optional string or null`

          format: email

      - `AnthropicActor object`

        - `type: optional "anthropic_actor"`

          default: anthropic_actor

        - `email_address: optional string or null`

          format: email

      - `SystemActor object`

        Automated background processing performed by Anthropic systems, acting
        without a user or customer credential.

        - `type: optional "system_actor"`

          default: system_actor

        - `service: optional string or null`

          Name of the automated process that performed the action, when known.

      - `AgentActor object`

        An agent acting under its own identity rather than a user's.

        - `type: optional "agent_actor"`

          default: agent_actor

        - `agent_id: string`

          The agent's ID, such as "cagt_01HX...".

      - `AdminAPIKeyActor object`

        - `type: optional "admin_api_key_actor"`

          default: admin_api_key_actor

        - `admin_api_key_id: string`

        - `ip_address: string`

        - `user_agent: string`

      - `ServiceAccountActor object`

        - `type: optional "service_account_actor"`

          default: service_account_actor

        - `ip_address: string`

        - `service_account_id: string`

        - `user_agent: string`

      - `ScimDirectorySyncActor object`

        - `type: optional "scim_directory_sync_actor"`

          default: scim_directory_sync_actor

        - `directory_id: string`

        - `workos_event_id: string`

        - `idp_connection_type: optional string or null`

      - `FederatedIdentityActor object`

        A federated external workload authenticated via a verified OIDC token.

        Carries the verified issuer, subject, and audience claims from the
        presented JWT.

        - `type: optional "federated_identity_actor"`

          default: federated_identity_actor

        - `issuer: string`

        - `subject: string`

        - `audience: optional array of string`

        - `ip_address: optional string or null`

        - `user_agent: optional string or null`

      - `FederatedActor object`

        An external identity asserted by a trusted provider — a cloud-provider
        gateway or a customer-registered federation issuer — acting without an
        Anthropic-provisioned account or service account.

        - `type: optional "federated_actor"`

          default: federated_actor

        - `provider: Aws or Azure or Gcp or Oidc`

          - `Aws object`

            Asserting party: the AWS account the organization is bound to.

            - `type: optional "aws"`

              default: aws

            - `account_id: string`

            - `signed_principal: string`

              The AWS-signed ARN of the IAM principal that requested the token.

          - `Azure object`

            Asserting party: the Azure subscription the organization is bound to.

            - `type: optional "azure"`

              default: azure

            - `subscription_id: string`

          - `Gcp object`

            Asserting party: the GCP project the organization is bound to.

            - `type: optional "gcp"`

              default: gcp

            - `project_number: string`

          - `Oidc object`

            Asserting party: a customer-registered OIDC federation issuer.

            - `type: optional "oidc"`

              default: oidc

            - `issuer: optional string or null`

              The federation issuer's URL. Null when the presented credential failed verification.

        - `ip_address: optional string or null`

        - `subject: optional string or null`

          The provider's verified identifier for the caller; its form depends on the provider.

        - `user_agent: optional string or null`

      - `AttestedDeviceActor object`

        An attested mobile device authenticated via Apple App Attest.

        - `type: optional "attested_device_actor"`

          default: attested_device_actor

        - `external_client_id: string`

        - `kid_hash: string`

        - `ip_address: optional string or null`

        - `user_agent: optional string or null`

    - `id: optional string`

      Unique identifier for the activity e.g. 'activity_abcd1234'

    - `created_at: optional string`

      When this activity occurred.

      format: date-time

    - `export_type: optional "conversations" or "unspecified" or "workbench" or null`

      Which data set was downloaded. Absent on records written before this field was introduced.

      - `"conversations"`

      - `"unspecified"`

      - `"workbench"`

    - `organization_id: optional string or null`

      Organization ID this activity is associated with

    - `organization_uuid: optional string or null`

      Organization UUID where the activity occurred. Null when the activity is not tied to an organization (for example, login and logout events or calls to the Compliance API).

    - `scope: optional "member_own_data" or "unspecified" or null`

      Breadth of the export: 'member_own_data' when it holds only the requesting member's own data. Absent on every other export, and on records written before this field was introduced.

      - `"member_own_data"`

      - `"unspecified"`

  - `OrgDataExportCompleted object`

    Organization data export was completed.

    - `type: optional "org_data_export_completed"`

      default: org_data_export_completed

    - `actor: APIActor or UserActor or UnauthenticatedUserActor or 9 more`

      - `APIActor object`

        - `type: optional "api_actor"`

          default: api_actor

        - `api_key_id: string`

        - `ip_address: string`

        - `user_agent: string`

      - `UserActor object`

        - `type: optional "user_actor"`

          default: user_actor

        - `email_address: string`

          format: email

        - `ip_address: string`

        - `user_agent: string`

        - `user_id: string`

      - `UnauthenticatedUserActor object`

        - `type: optional "unauthenticated_user_actor"`

          default: unauthenticated_user_actor

        - `ip_address: string`

        - `user_agent: string`

        - `unauthenticated_email_address: optional string or null`

          format: email

      - `AnthropicActor object`

        - `type: optional "anthropic_actor"`

          default: anthropic_actor

        - `email_address: optional string or null`

          format: email

      - `SystemActor object`

        Automated background processing performed by Anthropic systems, acting
        without a user or customer credential.

        - `type: optional "system_actor"`

          default: system_actor

        - `service: optional string or null`

          Name of the automated process that performed the action, when known.

      - `AgentActor object`

        An agent acting under its own identity rather than a user's.

        - `type: optional "agent_actor"`

          default: agent_actor

        - `agent_id: string`

          The agent's ID, such as "cagt_01HX...".

      - `AdminAPIKeyActor object`

        - `type: optional "admin_api_key_actor"`

          default: admin_api_key_actor

        - `admin_api_key_id: string`

        - `ip_address: string`

        - `user_agent: string`

      - `ServiceAccountActor object`

        - `type: optional "service_account_actor"`

          default: service_account_actor

        - `ip_address: string`

        - `service_account_id: string`

        - `user_agent: string`

      - `ScimDirectorySyncActor object`

        - `type: optional "scim_directory_sync_actor"`

          default: scim_directory_sync_actor

        - `directory_id: string`

        - `workos_event_id: string`

        - `idp_connection_type: optional string or null`

      - `FederatedIdentityActor object`

        A federated external workload authenticated via a verified OIDC token.

        Carries the verified issuer, subject, and audience claims from the
        presented JWT.

        - `type: optional "federated_identity_actor"`

          default: federated_identity_actor

        - `issuer: string`

        - `subject: string`

        - `audience: optional array of string`

        - `ip_address: optional string or null`

        - `user_agent: optional string or null`

      - `FederatedActor object`

        An external identity asserted by a trusted provider — a cloud-provider
        gateway or a customer-registered federation issuer — acting without an
        Anthropic-provisioned account or service account.

        - `type: optional "federated_actor"`

          default: federated_actor

        - `provider: Aws or Azure or Gcp or Oidc`

          - `Aws object`

            Asserting party: the AWS account the organization is bound to.

            - `type: optional "aws"`

              default: aws

            - `account_id: string`

            - `signed_principal: string`

              The AWS-signed ARN of the IAM principal that requested the token.

          - `Azure object`

            Asserting party: the Azure subscription the organization is bound to.

            - `type: optional "azure"`

              default: azure

            - `subscription_id: string`

          - `Gcp object`

            Asserting party: the GCP project the organization is bound to.

            - `type: optional "gcp"`

              default: gcp

            - `project_number: string`

          - `Oidc object`

            Asserting party: a customer-registered OIDC federation issuer.

            - `type: optional "oidc"`

              default: oidc

            - `issuer: optional string or null`

              The federation issuer's URL. Null when the presented credential failed verification.

        - `ip_address: optional string or null`

        - `subject: optional string or null`

          The provider's verified identifier for the caller; its form depends on the provider.

        - `user_agent: optional string or null`

      - `AttestedDeviceActor object`

        An attested mobile device authenticated via Apple App Attest.

        - `type: optional "attested_device_actor"`

          default: attested_device_actor

        - `external_client_id: string`

        - `kid_hash: string`

        - `ip_address: optional string or null`

        - `user_agent: optional string or null`

    - `id: optional string`

      Unique identifier for the activity e.g. 'activity_abcd1234'

    - `created_at: optional string`

      When this activity occurred.

      format: date-time

    - `export_type: optional "conversations" or "unspecified" or "workbench" or null`

      Which data set was exported. Absent on records written before this field was introduced.

      - `"conversations"`

      - `"unspecified"`

      - `"workbench"`

    - `organization_id: optional string or null`

      Organization ID this activity is associated with

    - `organization_uuid: optional string or null`

      Organization UUID where the activity occurred. Null when the activity is not tied to an organization (for example, login and logout events or calls to the Compliance API).

    - `scope: optional "member_own_data" or "unspecified" or null`

      Breadth of the export: 'member_own_data' when it holds only the requesting member's own data. Absent on every other export, and on records written before this field was introduced.

      - `"member_own_data"`

      - `"unspecified"`

  - `OrgDataExportStarted object`

    Organization data export was started.

    - `type: optional "org_data_export_started"`

      default: org_data_export_started

    - `actor: APIActor or UserActor or UnauthenticatedUserActor or 9 more`

      - `APIActor object`

        - `type: optional "api_actor"`

          default: api_actor

        - `api_key_id: string`

        - `ip_address: string`

        - `user_agent: string`

      - `UserActor object`

        - `type: optional "user_actor"`

          default: user_actor

        - `email_address: string`

          format: email

        - `ip_address: string`

        - `user_agent: string`

        - `user_id: string`

      - `UnauthenticatedUserActor object`

        - `type: optional "unauthenticated_user_actor"`

          default: unauthenticated_user_actor

        - `ip_address: string`

        - `user_agent: string`

        - `unauthenticated_email_address: optional string or null`

          format: email

      - `AnthropicActor object`

        - `type: optional "anthropic_actor"`

          default: anthropic_actor

        - `email_address: optional string or null`

          format: email

      - `SystemActor object`

        Automated background processing performed by Anthropic systems, acting
        without a user or customer credential.

        - `type: optional "system_actor"`

          default: system_actor

        - `service: optional string or null`

          Name of the automated process that performed the action, when known.

      - `AgentActor object`

        An agent acting under its own identity rather than a user's.

        - `type: optional "agent_actor"`

          default: agent_actor

        - `agent_id: string`

          The agent's ID, such as "cagt_01HX...".

      - `AdminAPIKeyActor object`

        - `type: optional "admin_api_key_actor"`

          default: admin_api_key_actor

        - `admin_api_key_id: string`

        - `ip_address: string`

        - `user_agent: string`

      - `ServiceAccountActor object`

        - `type: optional "service_account_actor"`

          default: service_account_actor

        - `ip_address: string`

        - `service_account_id: string`

        - `user_agent: string`

      - `ScimDirectorySyncActor object`

        - `type: optional "scim_directory_sync_actor"`

          default: scim_directory_sync_actor

        - `directory_id: string`

        - `workos_event_id: string`

        - `idp_connection_type: optional string or null`

      - `FederatedIdentityActor object`

        A federated external workload authenticated via a verified OIDC token.

        Carries the verified issuer, subject, and audience claims from the
        presented JWT.

        - `type: optional "federated_identity_actor"`

          default: federated_identity_actor

        - `issuer: string`

        - `subject: string`

        - `audience: optional array of string`

        - `ip_address: optional string or null`

        - `user_agent: optional string or null`

      - `FederatedActor object`

        An external identity asserted by a trusted provider — a cloud-provider
        gateway or a customer-registered federation issuer — acting without an
        Anthropic-provisioned account or service account.

        - `type: optional "federated_actor"`

          default: federated_actor

        - `provider: Aws or Azure or Gcp or Oidc`

          - `Aws object`

            Asserting party: the AWS account the organization is bound to.

            - `type: optional "aws"`

              default: aws

            - `account_id: string`

            - `signed_principal: string`

              The AWS-signed ARN of the IAM principal that requested the token.

          - `Azure object`

            Asserting party: the Azure subscription the organization is bound to.

            - `type: optional "azure"`

              default: azure

            - `subscription_id: string`

          - `Gcp object`

            Asserting party: the GCP project the organization is bound to.

            - `type: optional "gcp"`

              default: gcp

            - `project_number: string`

          - `Oidc object`

            Asserting party: a customer-registered OIDC federation issuer.

            - `type: optional "oidc"`

              default: oidc

            - `issuer: optional string or null`

              The federation issuer's URL. Null when the presented credential failed verification.

        - `ip_address: optional string or null`

        - `subject: optional string or null`

          The provider's verified identifier for the caller; its form depends on the provider.

        - `user_agent: optional string or null`

      - `AttestedDeviceActor object`

        An attested mobile device authenticated via Apple App Attest.

        - `type: optional "attested_device_actor"`

          default: attested_device_actor

        - `external_client_id: string`

        - `kid_hash: string`

        - `ip_address: optional string or null`

        - `user_agent: optional string or null`

    - `id: optional string`

      Unique identifier for the activity e.g. 'activity_abcd1234'

    - `created_at: optional string`

      When this activity occurred.

      format: date-time

    - `export_type: optional "conversations" or "unspecified" or "workbench" or null`

      Which data set was exported. Absent on records written before this field was introduced.

      - `"conversations"`

      - `"unspecified"`

      - `"workbench"`

    - `organization_id: optional string or null`

      Organization ID this activity is associated with

    - `organization_uuid: optional string or null`

      Organization UUID where the activity occurred. Null when the activity is not tied to an organization (for example, login and logout events or calls to the Compliance API).

    - `scope: optional "member_own_data" or "organization" or "unspecified" or null`

      Breadth of the export: 'member_own_data' when it holds only the requesting member's own data. Absent on every other export, and on records written before this field was introduced.

      - `"member_own_data"`

      - `"organization"`

      - `"unspecified"`

  - `OrgDataResidencyUpdated object`

    The organization's inference data residency settings were updated.

    - `type: optional "org_data_residency_updated"`

      default: org_data_residency_updated

    - `actor: APIActor or UserActor or UnauthenticatedUserActor or 9 more`

      - `APIActor object`

        - `type: optional "api_actor"`

          default: api_actor

        - `api_key_id: string`

        - `ip_address: string`

        - `user_agent: string`

      - `UserActor object`

        - `type: optional "user_actor"`

          default: user_actor

        - `email_address: string`

          format: email

        - `ip_address: string`

        - `user_agent: string`

        - `user_id: string`

      - `UnauthenticatedUserActor object`

        - `type: optional "unauthenticated_user_actor"`

          default: unauthenticated_user_actor

        - `ip_address: string`

        - `user_agent: string`

        - `unauthenticated_email_address: optional string or null`

          format: email

      - `AnthropicActor object`

        - `type: optional "anthropic_actor"`

          default: anthropic_actor

        - `email_address: optional string or null`

          format: email

      - `SystemActor object`

        Automated background processing performed by Anthropic systems, acting
        without a user or customer credential.

        - `type: optional "system_actor"`

          default: system_actor

        - `service: optional string or null`

          Name of the automated process that performed the action, when known.

      - `AgentActor object`

        An agent acting under its own identity rather than a user's.

        - `type: optional "agent_actor"`

          default: agent_actor

        - `agent_id: string`

          The agent's ID, such as "cagt_01HX...".

      - `AdminAPIKeyActor object`

        - `type: optional "admin_api_key_actor"`

          default: admin_api_key_actor

        - `admin_api_key_id: string`

        - `ip_address: string`

        - `user_agent: string`

      - `ServiceAccountActor object`

        - `type: optional "service_account_actor"`

          default: service_account_actor

        - `ip_address: string`

        - `service_account_id: string`

        - `user_agent: string`

      - `ScimDirectorySyncActor object`

        - `type: optional "scim_directory_sync_actor"`

          default: scim_directory_sync_actor

        - `directory_id: string`

        - `workos_event_id: string`

        - `idp_connection_type: optional string or null`

      - `FederatedIdentityActor object`

        A federated external workload authenticated via a verified OIDC token.

        Carries the verified issuer, subject, and audience claims from the
        presented JWT.

        - `type: optional "federated_identity_actor"`

          default: federated_identity_actor

        - `issuer: string`

        - `subject: string`

        - `audience: optional array of string`

        - `ip_address: optional string or null`

        - `user_agent: optional string or null`

      - `FederatedActor object`

        An external identity asserted by a trusted provider — a cloud-provider
        gateway or a customer-registered federation issuer — acting without an
        Anthropic-provisioned account or service account.

        - `type: optional "federated_actor"`

          default: federated_actor

        - `provider: Aws or Azure or Gcp or Oidc`

          - `Aws object`

            Asserting party: the AWS account the organization is bound to.

            - `type: optional "aws"`

              default: aws

            - `account_id: string`

            - `signed_principal: string`

              The AWS-signed ARN of the IAM principal that requested the token.

          - `Azure object`

            Asserting party: the Azure subscription the organization is bound to.

            - `type: optional "azure"`

              default: azure

            - `subscription_id: string`

          - `Gcp object`

            Asserting party: the GCP project the organization is bound to.

            - `type: optional "gcp"`

              default: gcp

            - `project_number: string`

          - `Oidc object`

            Asserting party: a customer-registered OIDC federation issuer.

            - `type: optional "oidc"`

              default: oidc

            - `issuer: optional string or null`

              The federation issuer's URL. Null when the presented credential failed verification.

        - `ip_address: optional string or null`

        - `subject: optional string or null`

          The provider's verified identifier for the caller; its form depends on the provider.

        - `user_agent: optional string or null`

      - `AttestedDeviceActor object`

        An attested mobile device authenticated via Apple App Attest.

        - `type: optional "attested_device_actor"`

          default: attested_device_actor

        - `external_client_id: string`

        - `kid_hash: string`

        - `ip_address: optional string or null`

        - `user_agent: optional string or null`

    - `id: optional string`

      Unique identifier for the activity e.g. 'activity_abcd1234'

    - `created_at: optional string`

      When this activity occurred.

      format: date-time

    - `organization_id: optional string or null`

      Organization ID this activity is associated with

    - `organization_uuid: optional string or null`

      Organization UUID where the activity occurred. Null when the activity is not tied to an organization (for example, login and logout events or calls to the Compliance API).

    - `updates: optional array of object`

      The field-level changes applied in this update

      - `type: "allowed_inference_geos" or "default_inference_geo" or "unspecified"`

        The data residency setting that changed

        - `"allowed_inference_geos"`

        - `"default_inference_geo"`

        - `"unspecified"`

      - `current_value: optional string or null`

        Setting value immediately after this change. For allowed_inference_geos: a comma-separated list of geo codes (e.g. 'global,us'), or the literal 'unrestricted'. For default_inference_geo: a single geo code.

      - `previous_value: optional string or null`

        Setting value immediately before this change. For allowed_inference_geos: a comma-separated list of geo codes (e.g. 'global,us'), or the literal 'unrestricted'. For default_inference_geo: a single geo code.

  - `OrgDeletedViaBulk object`

    Organization was deleted via bulk operation.

    - `type: optional "org_deleted_via_bulk"`

      default: org_deleted_via_bulk

    - `actor: APIActor or UserActor or UnauthenticatedUserActor or 9 more`

      - `APIActor object`

        - `type: optional "api_actor"`

          default: api_actor

        - `api_key_id: string`

        - `ip_address: string`

        - `user_agent: string`

      - `UserActor object`

        - `type: optional "user_actor"`

          default: user_actor

        - `email_address: string`

          format: email

        - `ip_address: string`

        - `user_agent: string`

        - `user_id: string`

      - `UnauthenticatedUserActor object`

        - `type: optional "unauthenticated_user_actor"`

          default: unauthenticated_user_actor

        - `ip_address: string`

        - `user_agent: string`

        - `unauthenticated_email_address: optional string or null`

          format: email

      - `AnthropicActor object`

        - `type: optional "anthropic_actor"`

          default: anthropic_actor

        - `email_address: optional string or null`

          format: email

      - `SystemActor object`

        Automated background processing performed by Anthropic systems, acting
        without a user or customer credential.

        - `type: optional "system_actor"`

          default: system_actor

        - `service: optional string or null`

          Name of the automated process that performed the action, when known.

      - `AgentActor object`

        An agent acting under its own identity rather than a user's.

        - `type: optional "agent_actor"`

          default: agent_actor

        - `agent_id: string`

          The agent's ID, such as "cagt_01HX...".

      - `AdminAPIKeyActor object`

        - `type: optional "admin_api_key_actor"`

          default: admin_api_key_actor

        - `admin_api_key_id: string`

        - `ip_address: string`

        - `user_agent: string`

      - `ServiceAccountActor object`

        - `type: optional "service_account_actor"`

          default: service_account_actor

        - `ip_address: string`

        - `service_account_id: string`

        - `user_agent: string`

      - `ScimDirectorySyncActor object`

        - `type: optional "scim_directory_sync_actor"`

          default: scim_directory_sync_actor

        - `directory_id: string`

        - `workos_event_id: string`

        - `idp_connection_type: optional string or null`

      - `FederatedIdentityActor object`

        A federated external workload authenticated via a verified OIDC token.

        Carries the verified issuer, subject, and audience claims from the
        presented JWT.

        - `type: optional "federated_identity_actor"`

          default: federated_identity_actor

        - `issuer: string`

        - `subject: string`

        - `audience: optional array of string`

        - `ip_address: optional string or null`

        - `user_agent: optional string or null`

      - `FederatedActor object`

        An external identity asserted by a trusted provider — a cloud-provider
        gateway or a customer-registered federation issuer — acting without an
        Anthropic-provisioned account or service account.

        - `type: optional "federated_actor"`

          default: federated_actor

        - `provider: Aws or Azure or Gcp or Oidc`

          - `Aws object`

            Asserting party: the AWS account the organization is bound to.

            - `type: optional "aws"`

              default: aws

            - `account_id: string`

            - `signed_principal: string`

              The AWS-signed ARN of the IAM principal that requested the token.

          - `Azure object`

            Asserting party: the Azure subscription the organization is bound to.

            - `type: optional "azure"`

              default: azure

            - `subscription_id: string`

          - `Gcp object`

            Asserting party: the GCP project the organization is bound to.

            - `type: optional "gcp"`

              default: gcp

            - `project_number: string`

          - `Oidc object`

            Asserting party: a customer-registered OIDC federation issuer.

            - `type: optional "oidc"`

              default: oidc

            - `issuer: optional string or null`

              The federation issuer's URL. Null when the presented credential failed verification.

        - `ip_address: optional string or null`

        - `subject: optional string or null`

          The provider's verified identifier for the caller; its form depends on the provider.

        - `user_agent: optional string or null`

      - `AttestedDeviceActor object`

        An attested mobile device authenticated via Apple App Attest.

        - `type: optional "attested_device_actor"`

          default: attested_device_actor

        - `external_client_id: string`

        - `kid_hash: string`

        - `ip_address: optional string or null`

        - `user_agent: optional string or null`

    - `id: optional string`

      Unique identifier for the activity e.g. 'activity_abcd1234'

    - `created_at: optional string`

      When this activity occurred.

      format: date-time

    - `organization_id: optional string or null`

      Organization ID this activity is associated with

    - `organization_uuid: optional string or null`

      Organization UUID where the activity occurred. Null when the activity is not tied to an organization (for example, login and logout events or calls to the Compliance API).

  - `OrgDeletionRequested object`

    Organization deletion was requested.

    - `type: optional "org_deletion_requested"`

      default: org_deletion_requested

    - `actor: APIActor or UserActor or UnauthenticatedUserActor or 9 more`

      - `APIActor object`

        - `type: optional "api_actor"`

          default: api_actor

        - `api_key_id: string`

        - `ip_address: string`

        - `user_agent: string`

      - `UserActor object`

        - `type: optional "user_actor"`

          default: user_actor

        - `email_address: string`

          format: email

        - `ip_address: string`

        - `user_agent: string`

        - `user_id: string`

      - `UnauthenticatedUserActor object`

        - `type: optional "unauthenticated_user_actor"`

          default: unauthenticated_user_actor

        - `ip_address: string`

        - `user_agent: string`

        - `unauthenticated_email_address: optional string or null`

          format: email

      - `AnthropicActor object`

        - `type: optional "anthropic_actor"`

          default: anthropic_actor

        - `email_address: optional string or null`

          format: email

      - `SystemActor object`

        Automated background processing performed by Anthropic systems, acting
        without a user or customer credential.

        - `type: optional "system_actor"`

          default: system_actor

        - `service: optional string or null`

          Name of the automated process that performed the action, when known.

      - `AgentActor object`

        An agent acting under its own identity rather than a user's.

        - `type: optional "agent_actor"`

          default: agent_actor

        - `agent_id: string`

          The agent's ID, such as "cagt_01HX...".

      - `AdminAPIKeyActor object`

        - `type: optional "admin_api_key_actor"`

          default: admin_api_key_actor

        - `admin_api_key_id: string`

        - `ip_address: string`

        - `user_agent: string`

      - `ServiceAccountActor object`

        - `type: optional "service_account_actor"`

          default: service_account_actor

        - `ip_address: string`

        - `service_account_id: string`

        - `user_agent: string`

      - `ScimDirectorySyncActor object`

        - `type: optional "scim_directory_sync_actor"`

          default: scim_directory_sync_actor

        - `directory_id: string`

        - `workos_event_id: string`

        - `idp_connection_type: optional string or null`

      - `FederatedIdentityActor object`

        A federated external workload authenticated via a verified OIDC token.

        Carries the verified issuer, subject, and audience claims from the
        presented JWT.

        - `type: optional "federated_identity_actor"`

          default: federated_identity_actor

        - `issuer: string`

        - `subject: string`

        - `audience: optional array of string`

        - `ip_address: optional string or null`

        - `user_agent: optional string or null`

      - `FederatedActor object`

        An external identity asserted by a trusted provider — a cloud-provider
        gateway or a customer-registered federation issuer — acting without an
        Anthropic-provisioned account or service account.

        - `type: optional "federated_actor"`

          default: federated_actor

        - `provider: Aws or Azure or Gcp or Oidc`

          - `Aws object`

            Asserting party: the AWS account the organization is bound to.

            - `type: optional "aws"`

              default: aws

            - `account_id: string`

            - `signed_principal: string`

              The AWS-signed ARN of the IAM principal that requested the token.

          - `Azure object`

            Asserting party: the Azure subscription the organization is bound to.

            - `type: optional "azure"`

              default: azure

            - `subscription_id: string`

          - `Gcp object`

            Asserting party: the GCP project the organization is bound to.

            - `type: optional "gcp"`

              default: gcp

            - `project_number: string`

          - `Oidc object`

            Asserting party: a customer-registered OIDC federation issuer.

            - `type: optional "oidc"`

              default: oidc

            - `issuer: optional string or null`

              The federation issuer's URL. Null when the presented credential failed verification.

        - `ip_address: optional string or null`

        - `subject: optional string or null`

          The provider's verified identifier for the caller; its form depends on the provider.

        - `user_agent: optional string or null`

      - `AttestedDeviceActor object`

        An attested mobile device authenticated via Apple App Attest.

        - `type: optional "attested_device_actor"`

          default: attested_device_actor

        - `external_client_id: string`

        - `kid_hash: string`

        - `ip_address: optional string or null`

        - `user_agent: optional string or null`

    - `id: optional string`

      Unique identifier for the activity e.g. 'activity_abcd1234'

    - `created_at: optional string`

      When this activity occurred.

      format: date-time

    - `organization_id: optional string or null`

      Organization ID this activity is associated with

    - `organization_uuid: optional string or null`

      Organization UUID where the activity occurred. Null when the activity is not tied to an organization (for example, login and logout events or calls to the Compliance API).

  - `OrgDirectoryResyncCompleted object`

    Organization directory resync completed successfully.

    - `type: optional "org_directory_resync_completed"`

      default: org_directory_resync_completed

    - `actor: APIActor or UserActor or UnauthenticatedUserActor or 9 more`

      - `APIActor object`

        - `type: optional "api_actor"`

          default: api_actor

        - `api_key_id: string`

        - `ip_address: string`

        - `user_agent: string`

      - `UserActor object`

        - `type: optional "user_actor"`

          default: user_actor

        - `email_address: string`

          format: email

        - `ip_address: string`

        - `user_agent: string`

        - `user_id: string`

      - `UnauthenticatedUserActor object`

        - `type: optional "unauthenticated_user_actor"`

          default: unauthenticated_user_actor

        - `ip_address: string`

        - `user_agent: string`

        - `unauthenticated_email_address: optional string or null`

          format: email

      - `AnthropicActor object`

        - `type: optional "anthropic_actor"`

          default: anthropic_actor

        - `email_address: optional string or null`

          format: email

      - `SystemActor object`

        Automated background processing performed by Anthropic systems, acting
        without a user or customer credential.

        - `type: optional "system_actor"`

          default: system_actor

        - `service: optional string or null`

          Name of the automated process that performed the action, when known.

      - `AgentActor object`

        An agent acting under its own identity rather than a user's.

        - `type: optional "agent_actor"`

          default: agent_actor

        - `agent_id: string`

          The agent's ID, such as "cagt_01HX...".

      - `AdminAPIKeyActor object`

        - `type: optional "admin_api_key_actor"`

          default: admin_api_key_actor

        - `admin_api_key_id: string`

        - `ip_address: string`

        - `user_agent: string`

      - `ServiceAccountActor object`

        - `type: optional "service_account_actor"`

          default: service_account_actor

        - `ip_address: string`

        - `service_account_id: string`

        - `user_agent: string`

      - `ScimDirectorySyncActor object`

        - `type: optional "scim_directory_sync_actor"`

          default: scim_directory_sync_actor

        - `directory_id: string`

        - `workos_event_id: string`

        - `idp_connection_type: optional string or null`

      - `FederatedIdentityActor object`

        A federated external workload authenticated via a verified OIDC token.

        Carries the verified issuer, subject, and audience claims from the
        presented JWT.

        - `type: optional "federated_identity_actor"`

          default: federated_identity_actor

        - `issuer: string`

        - `subject: string`

        - `audience: optional array of string`

        - `ip_address: optional string or null`

        - `user_agent: optional string or null`

      - `FederatedActor object`

        An external identity asserted by a trusted provider — a cloud-provider
        gateway or a customer-registered federation issuer — acting without an
        Anthropic-provisioned account or service account.

        - `type: optional "federated_actor"`

          default: federated_actor

        - `provider: Aws or Azure or Gcp or Oidc`

          - `Aws object`

            Asserting party: the AWS account the organization is bound to.

            - `type: optional "aws"`

              default: aws

            - `account_id: string`

            - `signed_principal: string`

              The AWS-signed ARN of the IAM principal that requested the token.

          - `Azure object`

            Asserting party: the Azure subscription the organization is bound to.

            - `type: optional "azure"`

              default: azure

            - `subscription_id: string`

          - `Gcp object`

            Asserting party: the GCP project the organization is bound to.

            - `type: optional "gcp"`

              default: gcp

            - `project_number: string`

          - `Oidc object`

            Asserting party: a customer-registered OIDC federation issuer.

            - `type: optional "oidc"`

              default: oidc

            - `issuer: optional string or null`

              The federation issuer's URL. Null when the presented credential failed verification.

        - `ip_address: optional string or null`

        - `subject: optional string or null`

          The provider's verified identifier for the caller; its form depends on the provider.

        - `user_agent: optional string or null`

      - `AttestedDeviceActor object`

        An attested mobile device authenticated via Apple App Attest.

        - `type: optional "attested_device_actor"`

          default: attested_device_actor

        - `external_client_id: string`

        - `kid_hash: string`

        - `ip_address: optional string or null`

        - `user_agent: optional string or null`

    - `resync_uuid: string`

      UUID identifying the directory resync run that completed.

    - `id: optional string`

      Unique identifier for the activity e.g. 'activity_abcd1234'

    - `created_at: optional string`

      When this activity occurred.

      format: date-time

    - `organization_id: optional string or null`

      Organization ID this activity is associated with

    - `organization_uuid: optional string or null`

      Organization UUID where the activity occurred. Null when the activity is not tied to an organization (for example, login and logout events or calls to the Compliance API).

  - `OrgDirectoryResyncFailed object`

    Organization directory resync failed.

    - `type: optional "org_directory_resync_failed"`

      default: org_directory_resync_failed

    - `actor: APIActor or UserActor or UnauthenticatedUserActor or 9 more`

      - `APIActor object`

        - `type: optional "api_actor"`

          default: api_actor

        - `api_key_id: string`

        - `ip_address: string`

        - `user_agent: string`

      - `UserActor object`

        - `type: optional "user_actor"`

          default: user_actor

        - `email_address: string`

          format: email

        - `ip_address: string`

        - `user_agent: string`

        - `user_id: string`

      - `UnauthenticatedUserActor object`

        - `type: optional "unauthenticated_user_actor"`

          default: unauthenticated_user_actor

        - `ip_address: string`

        - `user_agent: string`

        - `unauthenticated_email_address: optional string or null`

          format: email

      - `AnthropicActor object`

        - `type: optional "anthropic_actor"`

          default: anthropic_actor

        - `email_address: optional string or null`

          format: email

      - `SystemActor object`

        Automated background processing performed by Anthropic systems, acting
        without a user or customer credential.

        - `type: optional "system_actor"`

          default: system_actor

        - `service: optional string or null`

          Name of the automated process that performed the action, when known.

      - `AgentActor object`

        An agent acting under its own identity rather than a user's.

        - `type: optional "agent_actor"`

          default: agent_actor

        - `agent_id: string`

          The agent's ID, such as "cagt_01HX...".

      - `AdminAPIKeyActor object`

        - `type: optional "admin_api_key_actor"`

          default: admin_api_key_actor

        - `admin_api_key_id: string`

        - `ip_address: string`

        - `user_agent: string`

      - `ServiceAccountActor object`

        - `type: optional "service_account_actor"`

          default: service_account_actor

        - `ip_address: string`

        - `service_account_id: string`

        - `user_agent: string`

      - `ScimDirectorySyncActor object`

        - `type: optional "scim_directory_sync_actor"`

          default: scim_directory_sync_actor

        - `directory_id: string`

        - `workos_event_id: string`

        - `idp_connection_type: optional string or null`

      - `FederatedIdentityActor object`

        A federated external workload authenticated via a verified OIDC token.

        Carries the verified issuer, subject, and audience claims from the
        presented JWT.

        - `type: optional "federated_identity_actor"`

          default: federated_identity_actor

        - `issuer: string`

        - `subject: string`

        - `audience: optional array of string`

        - `ip_address: optional string or null`

        - `user_agent: optional string or null`

      - `FederatedActor object`

        An external identity asserted by a trusted provider — a cloud-provider
        gateway or a customer-registered federation issuer — acting without an
        Anthropic-provisioned account or service account.

        - `type: optional "federated_actor"`

          default: federated_actor

        - `provider: Aws or Azure or Gcp or Oidc`

          - `Aws object`

            Asserting party: the AWS account the organization is bound to.

            - `type: optional "aws"`

              default: aws

            - `account_id: string`

            - `signed_principal: string`

              The AWS-signed ARN of the IAM principal that requested the token.

          - `Azure object`

            Asserting party: the Azure subscription the organization is bound to.

            - `type: optional "azure"`

              default: azure

            - `subscription_id: string`

          - `Gcp object`

            Asserting party: the GCP project the organization is bound to.

            - `type: optional "gcp"`

              default: gcp

            - `project_number: string`

          - `Oidc object`

            Asserting party: a customer-registered OIDC federation issuer.

            - `type: optional "oidc"`

              default: oidc

            - `issuer: optional string or null`

              The federation issuer's URL. Null when the presented credential failed verification.

        - `ip_address: optional string or null`

        - `subject: optional string or null`

          The provider's verified identifier for the caller; its form depends on the provider.

        - `user_agent: optional string or null`

      - `AttestedDeviceActor object`

        An attested mobile device authenticated via Apple App Attest.

        - `type: optional "attested_device_actor"`

          default: attested_device_actor

        - `external_client_id: string`

        - `kid_hash: string`

        - `ip_address: optional string or null`

        - `user_agent: optional string or null`

    - `resync_uuid: string`

      UUID identifying the directory resync run that failed.

    - `id: optional string`

      Unique identifier for the activity e.g. 'activity_abcd1234'

    - `created_at: optional string`

      When this activity occurred.

      format: date-time

    - `organization_id: optional string or null`

      Organization ID this activity is associated with

    - `organization_uuid: optional string or null`

      Organization UUID where the activity occurred. Null when the activity is not tied to an organization (for example, login and logout events or calls to the Compliance API).

  - `OrgDirectoryResyncStarted object`

    Organization directory resync was started asynchronously.

    - `type: optional "org_directory_resync_started"`

      default: org_directory_resync_started

    - `actor: APIActor or UserActor or UnauthenticatedUserActor or 9 more`

      - `APIActor object`

        - `type: optional "api_actor"`

          default: api_actor

        - `api_key_id: string`

        - `ip_address: string`

        - `user_agent: string`

      - `UserActor object`

        - `type: optional "user_actor"`

          default: user_actor

        - `email_address: string`

          format: email

        - `ip_address: string`

        - `user_agent: string`

        - `user_id: string`

      - `UnauthenticatedUserActor object`

        - `type: optional "unauthenticated_user_actor"`

          default: unauthenticated_user_actor

        - `ip_address: string`

        - `user_agent: string`

        - `unauthenticated_email_address: optional string or null`

          format: email

      - `AnthropicActor object`

        - `type: optional "anthropic_actor"`

          default: anthropic_actor

        - `email_address: optional string or null`

          format: email

      - `SystemActor object`

        Automated background processing performed by Anthropic systems, acting
        without a user or customer credential.

        - `type: optional "system_actor"`

          default: system_actor

        - `service: optional string or null`

          Name of the automated process that performed the action, when known.

      - `AgentActor object`

        An agent acting under its own identity rather than a user's.

        - `type: optional "agent_actor"`

          default: agent_actor

        - `agent_id: string`

          The agent's ID, such as "cagt_01HX...".

      - `AdminAPIKeyActor object`

        - `type: optional "admin_api_key_actor"`

          default: admin_api_key_actor

        - `admin_api_key_id: string`

        - `ip_address: string`

        - `user_agent: string`

      - `ServiceAccountActor object`

        - `type: optional "service_account_actor"`

          default: service_account_actor

        - `ip_address: string`

        - `service_account_id: string`

        - `user_agent: string`

      - `ScimDirectorySyncActor object`

        - `type: optional "scim_directory_sync_actor"`

          default: scim_directory_sync_actor

        - `directory_id: string`

        - `workos_event_id: string`

        - `idp_connection_type: optional string or null`

      - `FederatedIdentityActor object`

        A federated external workload authenticated via a verified OIDC token.

        Carries the verified issuer, subject, and audience claims from the
        presented JWT.

        - `type: optional "federated_identity_actor"`

          default: federated_identity_actor

        - `issuer: string`

        - `subject: string`

        - `audience: optional array of string`

        - `ip_address: optional string or null`

        - `user_agent: optional string or null`

      - `FederatedActor object`

        An external identity asserted by a trusted provider — a cloud-provider
        gateway or a customer-registered federation issuer — acting without an
        Anthropic-provisioned account or service account.

        - `type: optional "federated_actor"`

          default: federated_actor

        - `provider: Aws or Azure or Gcp or Oidc`

          - `Aws object`

            Asserting party: the AWS account the organization is bound to.

            - `type: optional "aws"`

              default: aws

            - `account_id: string`

            - `signed_principal: string`

              The AWS-signed ARN of the IAM principal that requested the token.

          - `Azure object`

            Asserting party: the Azure subscription the organization is bound to.

            - `type: optional "azure"`

              default: azure

            - `subscription_id: string`

          - `Gcp object`

            Asserting party: the GCP project the organization is bound to.

            - `type: optional "gcp"`

              default: gcp

            - `project_number: string`

          - `Oidc object`

            Asserting party: a customer-registered OIDC federation issuer.

            - `type: optional "oidc"`

              default: oidc

            - `issuer: optional string or null`

              The federation issuer's URL. Null when the presented credential failed verification.

        - `ip_address: optional string or null`

        - `subject: optional string or null`

          The provider's verified identifier for the caller; its form depends on the provider.

        - `user_agent: optional string or null`

      - `AttestedDeviceActor object`

        An attested mobile device authenticated via Apple App Attest.

        - `type: optional "attested_device_actor"`

          default: attested_device_actor

        - `external_client_id: string`

        - `kid_hash: string`

        - `ip_address: optional string or null`

        - `user_agent: optional string or null`

    - `resync_uuid: string`

      UUID identifying this directory resync run

    - `id: optional string`

      Unique identifier for the activity e.g. 'activity_abcd1234'

    - `created_at: optional string`

      When this activity occurred.

      format: date-time

    - `organization_id: optional string or null`

      Organization ID this activity is associated with

    - `organization_uuid: optional string or null`

      Organization UUID where the activity occurred. Null when the activity is not tied to an organization (for example, login and logout events or calls to the Compliance API).

    - `sync_destinations: optional array of string`

      Sync destinations the resync targets (for example, accounts and rbac)

  - `OrgDirectorySyncActivated object`

    Organization directory sync was activated.

    - `type: optional "org_directory_sync_activated"`

      default: org_directory_sync_activated

    - `actor: APIActor or UserActor or UnauthenticatedUserActor or 9 more`

      - `APIActor object`

        - `type: optional "api_actor"`

          default: api_actor

        - `api_key_id: string`

        - `ip_address: string`

        - `user_agent: string`

      - `UserActor object`

        - `type: optional "user_actor"`

          default: user_actor

        - `email_address: string`

          format: email

        - `ip_address: string`

        - `user_agent: string`

        - `user_id: string`

      - `UnauthenticatedUserActor object`

        - `type: optional "unauthenticated_user_actor"`

          default: unauthenticated_user_actor

        - `ip_address: string`

        - `user_agent: string`

        - `unauthenticated_email_address: optional string or null`

          format: email

      - `AnthropicActor object`

        - `type: optional "anthropic_actor"`

          default: anthropic_actor

        - `email_address: optional string or null`

          format: email

      - `SystemActor object`

        Automated background processing performed by Anthropic systems, acting
        without a user or customer credential.

        - `type: optional "system_actor"`

          default: system_actor

        - `service: optional string or null`

          Name of the automated process that performed the action, when known.

      - `AgentActor object`

        An agent acting under its own identity rather than a user's.

        - `type: optional "agent_actor"`

          default: agent_actor

        - `agent_id: string`

          The agent's ID, such as "cagt_01HX...".

      - `AdminAPIKeyActor object`

        - `type: optional "admin_api_key_actor"`

          default: admin_api_key_actor

        - `admin_api_key_id: string`

        - `ip_address: string`

        - `user_agent: string`

      - `ServiceAccountActor object`

        - `type: optional "service_account_actor"`

          default: service_account_actor

        - `ip_address: string`

        - `service_account_id: string`

        - `user_agent: string`

      - `ScimDirectorySyncActor object`

        - `type: optional "scim_directory_sync_actor"`

          default: scim_directory_sync_actor

        - `directory_id: string`

        - `workos_event_id: string`

        - `idp_connection_type: optional string or null`

      - `FederatedIdentityActor object`

        A federated external workload authenticated via a verified OIDC token.

        Carries the verified issuer, subject, and audience claims from the
        presented JWT.

        - `type: optional "federated_identity_actor"`

          default: federated_identity_actor

        - `issuer: string`

        - `subject: string`

        - `audience: optional array of string`

        - `ip_address: optional string or null`

        - `user_agent: optional string or null`

      - `FederatedActor object`

        An external identity asserted by a trusted provider — a cloud-provider
        gateway or a customer-registered federation issuer — acting without an
        Anthropic-provisioned account or service account.

        - `type: optional "federated_actor"`

          default: federated_actor

        - `provider: Aws or Azure or Gcp or Oidc`

          - `Aws object`

            Asserting party: the AWS account the organization is bound to.

            - `type: optional "aws"`

              default: aws

            - `account_id: string`

            - `signed_principal: string`

              The AWS-signed ARN of the IAM principal that requested the token.

          - `Azure object`

            Asserting party: the Azure subscription the organization is bound to.

            - `type: optional "azure"`

              default: azure

            - `subscription_id: string`

          - `Gcp object`

            Asserting party: the GCP project the organization is bound to.

            - `type: optional "gcp"`

              default: gcp

            - `project_number: string`

          - `Oidc object`

            Asserting party: a customer-registered OIDC federation issuer.

            - `type: optional "oidc"`

              default: oidc

            - `issuer: optional string or null`

              The federation issuer's URL. Null when the presented credential failed verification.

        - `ip_address: optional string or null`

        - `subject: optional string or null`

          The provider's verified identifier for the caller; its form depends on the provider.

        - `user_agent: optional string or null`

      - `AttestedDeviceActor object`

        An attested mobile device authenticated via Apple App Attest.

        - `type: optional "attested_device_actor"`

          default: attested_device_actor

        - `external_client_id: string`

        - `kid_hash: string`

        - `ip_address: optional string or null`

        - `user_agent: optional string or null`

    - `id: optional string`

      Unique identifier for the activity e.g. 'activity_abcd1234'

    - `created_at: optional string`

      When this activity occurred.

      format: date-time

    - `organization_id: optional string or null`

      Organization ID this activity is associated with

    - `organization_uuid: optional string or null`

      Organization UUID where the activity occurred. Null when the activity is not tied to an organization (for example, login and logout events or calls to the Compliance API).

  - `OrgDirectorySyncAddInitiated object`

    Organization directory sync setup was initiated.

    - `type: optional "org_directory_sync_add_initiated"`

      default: org_directory_sync_add_initiated

    - `actor: APIActor or UserActor or UnauthenticatedUserActor or 9 more`

      - `APIActor object`

        - `type: optional "api_actor"`

          default: api_actor

        - `api_key_id: string`

        - `ip_address: string`

        - `user_agent: string`

      - `UserActor object`

        - `type: optional "user_actor"`

          default: user_actor

        - `email_address: string`

          format: email

        - `ip_address: string`

        - `user_agent: string`

        - `user_id: string`

      - `UnauthenticatedUserActor object`

        - `type: optional "unauthenticated_user_actor"`

          default: unauthenticated_user_actor

        - `ip_address: string`

        - `user_agent: string`

        - `unauthenticated_email_address: optional string or null`

          format: email

      - `AnthropicActor object`

        - `type: optional "anthropic_actor"`

          default: anthropic_actor

        - `email_address: optional string or null`

          format: email

      - `SystemActor object`

        Automated background processing performed by Anthropic systems, acting
        without a user or customer credential.

        - `type: optional "system_actor"`

          default: system_actor

        - `service: optional string or null`

          Name of the automated process that performed the action, when known.

      - `AgentActor object`

        An agent acting under its own identity rather than a user's.

        - `type: optional "agent_actor"`

          default: agent_actor

        - `agent_id: string`

          The agent's ID, such as "cagt_01HX...".

      - `AdminAPIKeyActor object`

        - `type: optional "admin_api_key_actor"`

          default: admin_api_key_actor

        - `admin_api_key_id: string`

        - `ip_address: string`

        - `user_agent: string`

      - `ServiceAccountActor object`

        - `type: optional "service_account_actor"`

          default: service_account_actor

        - `ip_address: string`

        - `service_account_id: string`

        - `user_agent: string`

      - `ScimDirectorySyncActor object`

        - `type: optional "scim_directory_sync_actor"`

          default: scim_directory_sync_actor

        - `directory_id: string`

        - `workos_event_id: string`

        - `idp_connection_type: optional string or null`

      - `FederatedIdentityActor object`

        A federated external workload authenticated via a verified OIDC token.

        Carries the verified issuer, subject, and audience claims from the
        presented JWT.

        - `type: optional "federated_identity_actor"`

          default: federated_identity_actor

        - `issuer: string`

        - `subject: string`

        - `audience: optional array of string`

        - `ip_address: optional string or null`

        - `user_agent: optional string or null`

      - `FederatedActor object`

        An external identity asserted by a trusted provider — a cloud-provider
        gateway or a customer-registered federation issuer — acting without an
        Anthropic-provisioned account or service account.

        - `type: optional "federated_actor"`

          default: federated_actor

        - `provider: Aws or Azure or Gcp or Oidc`

          - `Aws object`

            Asserting party: the AWS account the organization is bound to.

            - `type: optional "aws"`

              default: aws

            - `account_id: string`

            - `signed_principal: string`

              The AWS-signed ARN of the IAM principal that requested the token.

          - `Azure object`

            Asserting party: the Azure subscription the organization is bound to.

            - `type: optional "azure"`

              default: azure

            - `subscription_id: string`

          - `Gcp object`

            Asserting party: the GCP project the organization is bound to.

            - `type: optional "gcp"`

              default: gcp

            - `project_number: string`

          - `Oidc object`

            Asserting party: a customer-registered OIDC federation issuer.

            - `type: optional "oidc"`

              default: oidc

            - `issuer: optional string or null`

              The federation issuer's URL. Null when the presented credential failed verification.

        - `ip_address: optional string or null`

        - `subject: optional string or null`

          The provider's verified identifier for the caller; its form depends on the provider.

        - `user_agent: optional string or null`

      - `AttestedDeviceActor object`

        An attested mobile device authenticated via Apple App Attest.

        - `type: optional "attested_device_actor"`

          default: attested_device_actor

        - `external_client_id: string`

        - `kid_hash: string`

        - `ip_address: optional string or null`

        - `user_agent: optional string or null`

    - `id: optional string`

      Unique identifier for the activity e.g. 'activity_abcd1234'

    - `created_at: optional string`

      When this activity occurred.

      format: date-time

    - `organization_id: optional string or null`

      Organization ID this activity is associated with

    - `organization_uuid: optional string or null`

      Organization UUID where the activity occurred. Null when the activity is not tied to an organization (for example, login and logout events or calls to the Compliance API).

  - `OrgDirectorySyncDeleted object`

    Organization directory sync was deleted.

    - `type: optional "org_directory_sync_deleted"`

      default: org_directory_sync_deleted

    - `actor: APIActor or UserActor or UnauthenticatedUserActor or 9 more`

      - `APIActor object`

        - `type: optional "api_actor"`

          default: api_actor

        - `api_key_id: string`

        - `ip_address: string`

        - `user_agent: string`

      - `UserActor object`

        - `type: optional "user_actor"`

          default: user_actor

        - `email_address: string`

          format: email

        - `ip_address: string`

        - `user_agent: string`

        - `user_id: string`

      - `UnauthenticatedUserActor object`

        - `type: optional "unauthenticated_user_actor"`

          default: unauthenticated_user_actor

        - `ip_address: string`

        - `user_agent: string`

        - `unauthenticated_email_address: optional string or null`

          format: email

      - `AnthropicActor object`

        - `type: optional "anthropic_actor"`

          default: anthropic_actor

        - `email_address: optional string or null`

          format: email

      - `SystemActor object`

        Automated background processing performed by Anthropic systems, acting
        without a user or customer credential.

        - `type: optional "system_actor"`

          default: system_actor

        - `service: optional string or null`

          Name of the automated process that performed the action, when known.

      - `AgentActor object`

        An agent acting under its own identity rather than a user's.

        - `type: optional "agent_actor"`

          default: agent_actor

        - `agent_id: string`

          The agent's ID, such as "cagt_01HX...".

      - `AdminAPIKeyActor object`

        - `type: optional "admin_api_key_actor"`

          default: admin_api_key_actor

        - `admin_api_key_id: string`

        - `ip_address: string`

        - `user_agent: string`

      - `ServiceAccountActor object`

        - `type: optional "service_account_actor"`

          default: service_account_actor

        - `ip_address: string`

        - `service_account_id: string`

        - `user_agent: string`

      - `ScimDirectorySyncActor object`

        - `type: optional "scim_directory_sync_actor"`

          default: scim_directory_sync_actor

        - `directory_id: string`

        - `workos_event_id: string`

        - `idp_connection_type: optional string or null`

      - `FederatedIdentityActor object`

        A federated external workload authenticated via a verified OIDC token.

        Carries the verified issuer, subject, and audience claims from the
        presented JWT.

        - `type: optional "federated_identity_actor"`

          default: federated_identity_actor

        - `issuer: string`

        - `subject: string`

        - `audience: optional array of string`

        - `ip_address: optional string or null`

        - `user_agent: optional string or null`

      - `FederatedActor object`

        An external identity asserted by a trusted provider — a cloud-provider
        gateway or a customer-registered federation issuer — acting without an
        Anthropic-provisioned account or service account.

        - `type: optional "federated_actor"`

          default: federated_actor

        - `provider: Aws or Azure or Gcp or Oidc`

          - `Aws object`

            Asserting party: the AWS account the organization is bound to.

            - `type: optional "aws"`

              default: aws

            - `account_id: string`

            - `signed_principal: string`

              The AWS-signed ARN of the IAM principal that requested the token.

          - `Azure object`

            Asserting party: the Azure subscription the organization is bound to.

            - `type: optional "azure"`

              default: azure

            - `subscription_id: string`

          - `Gcp object`

            Asserting party: the GCP project the organization is bound to.

            - `type: optional "gcp"`

              default: gcp

            - `project_number: string`

          - `Oidc object`

            Asserting party: a customer-registered OIDC federation issuer.

            - `type: optional "oidc"`

              default: oidc

            - `issuer: optional string or null`

              The federation issuer's URL. Null when the presented credential failed verification.

        - `ip_address: optional string or null`

        - `subject: optional string or null`

          The provider's verified identifier for the caller; its form depends on the provider.

        - `user_agent: optional string or null`

      - `AttestedDeviceActor object`

        An attested mobile device authenticated via Apple App Attest.

        - `type: optional "attested_device_actor"`

          default: attested_device_actor

        - `external_client_id: string`

        - `kid_hash: string`

        - `ip_address: optional string or null`

        - `user_agent: optional string or null`

    - `id: optional string`

      Unique identifier for the activity e.g. 'activity_abcd1234'

    - `created_at: optional string`

      When this activity occurred.

      format: date-time

    - `organization_id: optional string or null`

      Organization ID this activity is associated with

    - `organization_uuid: optional string or null`

      Organization UUID where the activity occurred. Null when the activity is not tied to an organization (for example, login and logout events or calls to the Compliance API).

  - `OrgDiscoverabilityDisabled object`

    Admin disabled organization discoverability.

    - `type: optional "org_discoverability_disabled"`

      default: org_discoverability_disabled

    - `actor: APIActor or UserActor or UnauthenticatedUserActor or 9 more`

      - `APIActor object`

        - `type: optional "api_actor"`

          default: api_actor

        - `api_key_id: string`

        - `ip_address: string`

        - `user_agent: string`

      - `UserActor object`

        - `type: optional "user_actor"`

          default: user_actor

        - `email_address: string`

          format: email

        - `ip_address: string`

        - `user_agent: string`

        - `user_id: string`

      - `UnauthenticatedUserActor object`

        - `type: optional "unauthenticated_user_actor"`

          default: unauthenticated_user_actor

        - `ip_address: string`

        - `user_agent: string`

        - `unauthenticated_email_address: optional string or null`

          format: email

      - `AnthropicActor object`

        - `type: optional "anthropic_actor"`

          default: anthropic_actor

        - `email_address: optional string or null`

          format: email

      - `SystemActor object`

        Automated background processing performed by Anthropic systems, acting
        without a user or customer credential.

        - `type: optional "system_actor"`

          default: system_actor

        - `service: optional string or null`

          Name of the automated process that performed the action, when known.

      - `AgentActor object`

        An agent acting under its own identity rather than a user's.

        - `type: optional "agent_actor"`

          default: agent_actor

        - `agent_id: string`

          The agent's ID, such as "cagt_01HX...".

      - `AdminAPIKeyActor object`

        - `type: optional "admin_api_key_actor"`

          default: admin_api_key_actor

        - `admin_api_key_id: string`

        - `ip_address: string`

        - `user_agent: string`

      - `ServiceAccountActor object`

        - `type: optional "service_account_actor"`

          default: service_account_actor

        - `ip_address: string`

        - `service_account_id: string`

        - `user_agent: string`

      - `ScimDirectorySyncActor object`

        - `type: optional "scim_directory_sync_actor"`

          default: scim_directory_sync_actor

        - `directory_id: string`

        - `workos_event_id: string`

        - `idp_connection_type: optional string or null`

      - `FederatedIdentityActor object`

        A federated external workload authenticated via a verified OIDC token.

        Carries the verified issuer, subject, and audience claims from the
        presented JWT.

        - `type: optional "federated_identity_actor"`

          default: federated_identity_actor

        - `issuer: string`

        - `subject: string`

        - `audience: optional array of string`

        - `ip_address: optional string or null`

        - `user_agent: optional string or null`

      - `FederatedActor object`

        An external identity asserted by a trusted provider — a cloud-provider
        gateway or a customer-registered federation issuer — acting without an
        Anthropic-provisioned account or service account.

        - `type: optional "federated_actor"`

          default: federated_actor

        - `provider: Aws or Azure or Gcp or Oidc`

          - `Aws object`

            Asserting party: the AWS account the organization is bound to.

            - `type: optional "aws"`

              default: aws

            - `account_id: string`

            - `signed_principal: string`

              The AWS-signed ARN of the IAM principal that requested the token.

          - `Azure object`

            Asserting party: the Azure subscription the organization is bound to.

            - `type: optional "azure"`

              default: azure

            - `subscription_id: string`

          - `Gcp object`

            Asserting party: the GCP project the organization is bound to.

            - `type: optional "gcp"`

              default: gcp

            - `project_number: string`

          - `Oidc object`

            Asserting party: a customer-registered OIDC federation issuer.

            - `type: optional "oidc"`

              default: oidc

            - `issuer: optional string or null`

              The federation issuer's URL. Null when the presented credential failed verification.

        - `ip_address: optional string or null`

        - `subject: optional string or null`

          The provider's verified identifier for the caller; its form depends on the provider.

        - `user_agent: optional string or null`

      - `AttestedDeviceActor object`

        An attested mobile device authenticated via Apple App Attest.

        - `type: optional "attested_device_actor"`

          default: attested_device_actor

        - `external_client_id: string`

        - `kid_hash: string`

        - `ip_address: optional string or null`

        - `user_agent: optional string or null`

    - `id: optional string`

      Unique identifier for the activity e.g. 'activity_abcd1234'

    - `created_at: optional string`

      When this activity occurred.

      format: date-time

    - `organization_id: optional string or null`

      Organization ID this activity is associated with

    - `organization_uuid: optional string or null`

      Organization UUID where the activity occurred. Null when the activity is not tied to an organization (for example, login and logout events or calls to the Compliance API).

  - `OrgDiscoverabilityEnabled object`

    Admin enabled organization discoverability.

    - `type: optional "org_discoverability_enabled"`

      default: org_discoverability_enabled

    - `actor: APIActor or UserActor or UnauthenticatedUserActor or 9 more`

      - `APIActor object`

        - `type: optional "api_actor"`

          default: api_actor

        - `api_key_id: string`

        - `ip_address: string`

        - `user_agent: string`

      - `UserActor object`

        - `type: optional "user_actor"`

          default: user_actor

        - `email_address: string`

          format: email

        - `ip_address: string`

        - `user_agent: string`

        - `user_id: string`

      - `UnauthenticatedUserActor object`

        - `type: optional "unauthenticated_user_actor"`

          default: unauthenticated_user_actor

        - `ip_address: string`

        - `user_agent: string`

        - `unauthenticated_email_address: optional string or null`

          format: email

      - `AnthropicActor object`

        - `type: optional "anthropic_actor"`

          default: anthropic_actor

        - `email_address: optional string or null`

          format: email

      - `SystemActor object`

        Automated background processing performed by Anthropic systems, acting
        without a user or customer credential.

        - `type: optional "system_actor"`

          default: system_actor

        - `service: optional string or null`

          Name of the automated process that performed the action, when known.

      - `AgentActor object`

        An agent acting under its own identity rather than a user's.

        - `type: optional "agent_actor"`

          default: agent_actor

        - `agent_id: string`

          The agent's ID, such as "cagt_01HX...".

      - `AdminAPIKeyActor object`

        - `type: optional "admin_api_key_actor"`

          default: admin_api_key_actor

        - `admin_api_key_id: string`

        - `ip_address: string`

        - `user_agent: string`

      - `ServiceAccountActor object`

        - `type: optional "service_account_actor"`

          default: service_account_actor

        - `ip_address: string`

        - `service_account_id: string`

        - `user_agent: string`

      - `ScimDirectorySyncActor object`

        - `type: optional "scim_directory_sync_actor"`

          default: scim_directory_sync_actor

        - `directory_id: string`

        - `workos_event_id: string`

        - `idp_connection_type: optional string or null`

      - `FederatedIdentityActor object`

        A federated external workload authenticated via a verified OIDC token.

        Carries the verified issuer, subject, and audience claims from the
        presented JWT.

        - `type: optional "federated_identity_actor"`

          default: federated_identity_actor

        - `issuer: string`

        - `subject: string`

        - `audience: optional array of string`

        - `ip_address: optional string or null`

        - `user_agent: optional string or null`

      - `FederatedActor object`

        An external identity asserted by a trusted provider — a cloud-provider
        gateway or a customer-registered federation issuer — acting without an
        Anthropic-provisioned account or service account.

        - `type: optional "federated_actor"`

          default: federated_actor

        - `provider: Aws or Azure or Gcp or Oidc`

          - `Aws object`

            Asserting party: the AWS account the organization is bound to.

            - `type: optional "aws"`

              default: aws

            - `account_id: string`

            - `signed_principal: string`

              The AWS-signed ARN of the IAM principal that requested the token.

          - `Azure object`

            Asserting party: the Azure subscription the organization is bound to.

            - `type: optional "azure"`

              default: azure

            - `subscription_id: string`

          - `Gcp object`

            Asserting party: the GCP project the organization is bound to.

            - `type: optional "gcp"`

              default: gcp

            - `project_number: string`

          - `Oidc object`

            Asserting party: a customer-registered OIDC federation issuer.

            - `type: optional "oidc"`

              default: oidc

            - `issuer: optional string or null`

              The federation issuer's URL. Null when the presented credential failed verification.

        - `ip_address: optional string or null`

        - `subject: optional string or null`

          The provider's verified identifier for the caller; its form depends on the provider.

        - `user_agent: optional string or null`

      - `AttestedDeviceActor object`

        An attested mobile device authenticated via Apple App Attest.

        - `type: optional "attested_device_actor"`

          default: attested_device_actor

        - `external_client_id: string`

        - `kid_hash: string`

        - `ip_address: optional string or null`

        - `user_agent: optional string or null`

    - `id: optional string`

      Unique identifier for the activity e.g. 'activity_abcd1234'

    - `created_at: optional string`

      When this activity occurred.

      format: date-time

    - `organization_id: optional string or null`

      Organization ID this activity is associated with

    - `organization_uuid: optional string or null`

      Organization UUID where the activity occurred. Null when the activity is not tied to an organization (for example, login and logout events or calls to the Compliance API).

  - `OrgDiscoverabilitySettingsUpdated object`

    Admin updated organization discoverability settings.

    - `type: optional "org_discoverability_settings_updated"`

      default: org_discoverability_settings_updated

    - `actor: APIActor or UserActor or UnauthenticatedUserActor or 9 more`

      - `APIActor object`

        - `type: optional "api_actor"`

          default: api_actor

        - `api_key_id: string`

        - `ip_address: string`

        - `user_agent: string`

      - `UserActor object`

        - `type: optional "user_actor"`

          default: user_actor

        - `email_address: string`

          format: email

        - `ip_address: string`

        - `user_agent: string`

        - `user_id: string`

      - `UnauthenticatedUserActor object`

        - `type: optional "unauthenticated_user_actor"`

          default: unauthenticated_user_actor

        - `ip_address: string`

        - `user_agent: string`

        - `unauthenticated_email_address: optional string or null`

          format: email

      - `AnthropicActor object`

        - `type: optional "anthropic_actor"`

          default: anthropic_actor

        - `email_address: optional string or null`

          format: email

      - `SystemActor object`

        Automated background processing performed by Anthropic systems, acting
        without a user or customer credential.

        - `type: optional "system_actor"`

          default: system_actor

        - `service: optional string or null`

          Name of the automated process that performed the action, when known.

      - `AgentActor object`

        An agent acting under its own identity rather than a user's.

        - `type: optional "agent_actor"`

          default: agent_actor

        - `agent_id: string`

          The agent's ID, such as "cagt_01HX...".

      - `AdminAPIKeyActor object`

        - `type: optional "admin_api_key_actor"`

          default: admin_api_key_actor

        - `admin_api_key_id: string`

        - `ip_address: string`

        - `user_agent: string`

      - `ServiceAccountActor object`

        - `type: optional "service_account_actor"`

          default: service_account_actor

        - `ip_address: string`

        - `service_account_id: string`

        - `user_agent: string`

      - `ScimDirectorySyncActor object`

        - `type: optional "scim_directory_sync_actor"`

          default: scim_directory_sync_actor

        - `directory_id: string`

        - `workos_event_id: string`

        - `idp_connection_type: optional string or null`

      - `FederatedIdentityActor object`

        A federated external workload authenticated via a verified OIDC token.

        Carries the verified issuer, subject, and audience claims from the
        presented JWT.

        - `type: optional "federated_identity_actor"`

          default: federated_identity_actor

        - `issuer: string`

        - `subject: string`

        - `audience: optional array of string`

        - `ip_address: optional string or null`

        - `user_agent: optional string or null`

      - `FederatedActor object`

        An external identity asserted by a trusted provider — a cloud-provider
        gateway or a customer-registered federation issuer — acting without an
        Anthropic-provisioned account or service account.

        - `type: optional "federated_actor"`

          default: federated_actor

        - `provider: Aws or Azure or Gcp or Oidc`

          - `Aws object`

            Asserting party: the AWS account the organization is bound to.

            - `type: optional "aws"`

              default: aws

            - `account_id: string`

            - `signed_principal: string`

              The AWS-signed ARN of the IAM principal that requested the token.

          - `Azure object`

            Asserting party: the Azure subscription the organization is bound to.

            - `type: optional "azure"`

              default: azure

            - `subscription_id: string`

          - `Gcp object`

            Asserting party: the GCP project the organization is bound to.

            - `type: optional "gcp"`

              default: gcp

            - `project_number: string`

          - `Oidc object`

            Asserting party: a customer-registered OIDC federation issuer.

            - `type: optional "oidc"`

              default: oidc

            - `issuer: optional string or null`

              The federation issuer's URL. Null when the presented credential failed verification.

        - `ip_address: optional string or null`

        - `subject: optional string or null`

          The provider's verified identifier for the caller; its form depends on the provider.

        - `user_agent: optional string or null`

      - `AttestedDeviceActor object`

        An attested mobile device authenticated via Apple App Attest.

        - `type: optional "attested_device_actor"`

          default: attested_device_actor

        - `external_client_id: string`

        - `kid_hash: string`

        - `ip_address: optional string or null`

        - `user_agent: optional string or null`

    - `id: optional string`

      Unique identifier for the activity e.g. 'activity_abcd1234'

    - `created_at: optional string`

      When this activity occurred.

      format: date-time

    - `organization_id: optional string or null`

      Organization ID this activity is associated with

    - `organization_uuid: optional string or null`

      Organization UUID where the activity occurred. Null when the activity is not tied to an organization (for example, login and logout events or calls to the Compliance API).

  - `OrgDomainAddInitiated object`

    Organization domain verification was initiated.

    - `type: optional "org_domain_add_initiated"`

      default: org_domain_add_initiated

    - `actor: APIActor or UserActor or UnauthenticatedUserActor or 9 more`

      - `APIActor object`

        - `type: optional "api_actor"`

          default: api_actor

        - `api_key_id: string`

        - `ip_address: string`

        - `user_agent: string`

      - `UserActor object`

        - `type: optional "user_actor"`

          default: user_actor

        - `email_address: string`

          format: email

        - `ip_address: string`

        - `user_agent: string`

        - `user_id: string`

      - `UnauthenticatedUserActor object`

        - `type: optional "unauthenticated_user_actor"`

          default: unauthenticated_user_actor

        - `ip_address: string`

        - `user_agent: string`

        - `unauthenticated_email_address: optional string or null`

          format: email

      - `AnthropicActor object`

        - `type: optional "anthropic_actor"`

          default: anthropic_actor

        - `email_address: optional string or null`

          format: email

      - `SystemActor object`

        Automated background processing performed by Anthropic systems, acting
        without a user or customer credential.

        - `type: optional "system_actor"`

          default: system_actor

        - `service: optional string or null`

          Name of the automated process that performed the action, when known.

      - `AgentActor object`

        An agent acting under its own identity rather than a user's.

        - `type: optional "agent_actor"`

          default: agent_actor

        - `agent_id: string`

          The agent's ID, such as "cagt_01HX...".

      - `AdminAPIKeyActor object`

        - `type: optional "admin_api_key_actor"`

          default: admin_api_key_actor

        - `admin_api_key_id: string`

        - `ip_address: string`

        - `user_agent: string`

      - `ServiceAccountActor object`

        - `type: optional "service_account_actor"`

          default: service_account_actor

        - `ip_address: string`

        - `service_account_id: string`

        - `user_agent: string`

      - `ScimDirectorySyncActor object`

        - `type: optional "scim_directory_sync_actor"`

          default: scim_directory_sync_actor

        - `directory_id: string`

        - `workos_event_id: string`

        - `idp_connection_type: optional string or null`

      - `FederatedIdentityActor object`

        A federated external workload authenticated via a verified OIDC token.

        Carries the verified issuer, subject, and audience claims from the
        presented JWT.

        - `type: optional "federated_identity_actor"`

          default: federated_identity_actor

        - `issuer: string`

        - `subject: string`

        - `audience: optional array of string`

        - `ip_address: optional string or null`

        - `user_agent: optional string or null`

      - `FederatedActor object`

        An external identity asserted by a trusted provider — a cloud-provider
        gateway or a customer-registered federation issuer — acting without an
        Anthropic-provisioned account or service account.

        - `type: optional "federated_actor"`

          default: federated_actor

        - `provider: Aws or Azure or Gcp or Oidc`

          - `Aws object`

            Asserting party: the AWS account the organization is bound to.

            - `type: optional "aws"`

              default: aws

            - `account_id: string`

            - `signed_principal: string`

              The AWS-signed ARN of the IAM principal that requested the token.

          - `Azure object`

            Asserting party: the Azure subscription the organization is bound to.

            - `type: optional "azure"`

              default: azure

            - `subscription_id: string`

          - `Gcp object`

            Asserting party: the GCP project the organization is bound to.

            - `type: optional "gcp"`

              default: gcp

            - `project_number: string`

          - `Oidc object`

            Asserting party: a customer-registered OIDC federation issuer.

            - `type: optional "oidc"`

              default: oidc

            - `issuer: optional string or null`

              The federation issuer's URL. Null when the presented credential failed verification.

        - `ip_address: optional string or null`

        - `subject: optional string or null`

          The provider's verified identifier for the caller; its form depends on the provider.

        - `user_agent: optional string or null`

      - `AttestedDeviceActor object`

        An attested mobile device authenticated via Apple App Attest.

        - `type: optional "attested_device_actor"`

          default: attested_device_actor

        - `external_client_id: string`

        - `kid_hash: string`

        - `ip_address: optional string or null`

        - `user_agent: optional string or null`

    - `id: optional string`

      Unique identifier for the activity e.g. 'activity_abcd1234'

    - `created_at: optional string`

      When this activity occurred.

      format: date-time

    - `organization_id: optional string or null`

      Organization ID this activity is associated with

    - `organization_uuid: optional string or null`

      Organization UUID where the activity occurred. Null when the activity is not tied to an organization (for example, login and logout events or calls to the Compliance API).

  - `OrgDomainRemoved object`

    Organization domain was removed.

    - `type: optional "org_domain_removed"`

      default: org_domain_removed

    - `actor: APIActor or UserActor or UnauthenticatedUserActor or 9 more`

      - `APIActor object`

        - `type: optional "api_actor"`

          default: api_actor

        - `api_key_id: string`

        - `ip_address: string`

        - `user_agent: string`

      - `UserActor object`

        - `type: optional "user_actor"`

          default: user_actor

        - `email_address: string`

          format: email

        - `ip_address: string`

        - `user_agent: string`

        - `user_id: string`

      - `UnauthenticatedUserActor object`

        - `type: optional "unauthenticated_user_actor"`

          default: unauthenticated_user_actor

        - `ip_address: string`

        - `user_agent: string`

        - `unauthenticated_email_address: optional string or null`

          format: email

      - `AnthropicActor object`

        - `type: optional "anthropic_actor"`

          default: anthropic_actor

        - `email_address: optional string or null`

          format: email

      - `SystemActor object`

        Automated background processing performed by Anthropic systems, acting
        without a user or customer credential.

        - `type: optional "system_actor"`

          default: system_actor

        - `service: optional string or null`

          Name of the automated process that performed the action, when known.

      - `AgentActor object`

        An agent acting under its own identity rather than a user's.

        - `type: optional "agent_actor"`

          default: agent_actor

        - `agent_id: string`

          The agent's ID, such as "cagt_01HX...".

      - `AdminAPIKeyActor object`

        - `type: optional "admin_api_key_actor"`

          default: admin_api_key_actor

        - `admin_api_key_id: string`

        - `ip_address: string`

        - `user_agent: string`

      - `ServiceAccountActor object`

        - `type: optional "service_account_actor"`

          default: service_account_actor

        - `ip_address: string`

        - `service_account_id: string`

        - `user_agent: string`

      - `ScimDirectorySyncActor object`

        - `type: optional "scim_directory_sync_actor"`

          default: scim_directory_sync_actor

        - `directory_id: string`

        - `workos_event_id: string`

        - `idp_connection_type: optional string or null`

      - `FederatedIdentityActor object`

        A federated external workload authenticated via a verified OIDC token.

        Carries the verified issuer, subject, and audience claims from the
        presented JWT.

        - `type: optional "federated_identity_actor"`

          default: federated_identity_actor

        - `issuer: string`

        - `subject: string`

        - `audience: optional array of string`

        - `ip_address: optional string or null`

        - `user_agent: optional string or null`

      - `FederatedActor object`

        An external identity asserted by a trusted provider — a cloud-provider
        gateway or a customer-registered federation issuer — acting without an
        Anthropic-provisioned account or service account.

        - `type: optional "federated_actor"`

          default: federated_actor

        - `provider: Aws or Azure or Gcp or Oidc`

          - `Aws object`

            Asserting party: the AWS account the organization is bound to.

            - `type: optional "aws"`

              default: aws

            - `account_id: string`

            - `signed_principal: string`

              The AWS-signed ARN of the IAM principal that requested the token.

          - `Azure object`

            Asserting party: the Azure subscription the organization is bound to.

            - `type: optional "azure"`

              default: azure

            - `subscription_id: string`

          - `Gcp object`

            Asserting party: the GCP project the organization is bound to.

            - `type: optional "gcp"`

              default: gcp

            - `project_number: string`

          - `Oidc object`

            Asserting party: a customer-registered OIDC federation issuer.

            - `type: optional "oidc"`

              default: oidc

            - `issuer: optional string or null`

              The federation issuer's URL. Null when the presented credential failed verification.

        - `ip_address: optional string or null`

        - `subject: optional string or null`

          The provider's verified identifier for the caller; its form depends on the provider.

        - `user_agent: optional string or null`

      - `AttestedDeviceActor object`

        An attested mobile device authenticated via Apple App Attest.

        - `type: optional "attested_device_actor"`

          default: attested_device_actor

        - `external_client_id: string`

        - `kid_hash: string`

        - `ip_address: optional string or null`

        - `user_agent: optional string or null`

    - `id: optional string`

      Unique identifier for the activity e.g. 'activity_abcd1234'

    - `created_at: optional string`

      When this activity occurred.

      format: date-time

    - `domain: optional string or null`

      The email domain that was removed from the organization, e.g. "example.com".

    - `organization_id: optional string or null`

      Organization ID this activity is associated with

    - `organization_uuid: optional string or null`

      Organization UUID where the activity occurred. Null when the activity is not tied to an organization (for example, login and logout events or calls to the Compliance API).

  - `OrgDomainSSOEnforcementUpdated object`

    A verified domain's single sign-on requirement changed, per surface.

    - `type: optional "org_domain_sso_enforcement_updated"`

      default: org_domain_sso_enforcement_updated

    - `actor: APIActor or UserActor or UnauthenticatedUserActor or 9 more`

      - `APIActor object`

        - `type: optional "api_actor"`

          default: api_actor

        - `api_key_id: string`

        - `ip_address: string`

        - `user_agent: string`

      - `UserActor object`

        - `type: optional "user_actor"`

          default: user_actor

        - `email_address: string`

          format: email

        - `ip_address: string`

        - `user_agent: string`

        - `user_id: string`

      - `UnauthenticatedUserActor object`

        - `type: optional "unauthenticated_user_actor"`

          default: unauthenticated_user_actor

        - `ip_address: string`

        - `user_agent: string`

        - `unauthenticated_email_address: optional string or null`

          format: email

      - `AnthropicActor object`

        - `type: optional "anthropic_actor"`

          default: anthropic_actor

        - `email_address: optional string or null`

          format: email

      - `SystemActor object`

        Automated background processing performed by Anthropic systems, acting
        without a user or customer credential.

        - `type: optional "system_actor"`

          default: system_actor

        - `service: optional string or null`

          Name of the automated process that performed the action, when known.

      - `AgentActor object`

        An agent acting under its own identity rather than a user's.

        - `type: optional "agent_actor"`

          default: agent_actor

        - `agent_id: string`

          The agent's ID, such as "cagt_01HX...".

      - `AdminAPIKeyActor object`

        - `type: optional "admin_api_key_actor"`

          default: admin_api_key_actor

        - `admin_api_key_id: string`

        - `ip_address: string`

        - `user_agent: string`

      - `ServiceAccountActor object`

        - `type: optional "service_account_actor"`

          default: service_account_actor

        - `ip_address: string`

        - `service_account_id: string`

        - `user_agent: string`

      - `ScimDirectorySyncActor object`

        - `type: optional "scim_directory_sync_actor"`

          default: scim_directory_sync_actor

        - `directory_id: string`

        - `workos_event_id: string`

        - `idp_connection_type: optional string or null`

      - `FederatedIdentityActor object`

        A federated external workload authenticated via a verified OIDC token.

        Carries the verified issuer, subject, and audience claims from the
        presented JWT.

        - `type: optional "federated_identity_actor"`

          default: federated_identity_actor

        - `issuer: string`

        - `subject: string`

        - `audience: optional array of string`

        - `ip_address: optional string or null`

        - `user_agent: optional string or null`

      - `FederatedActor object`

        An external identity asserted by a trusted provider — a cloud-provider
        gateway or a customer-registered federation issuer — acting without an
        Anthropic-provisioned account or service account.

        - `type: optional "federated_actor"`

          default: federated_actor

        - `provider: Aws or Azure or Gcp or Oidc`

          - `Aws object`

            Asserting party: the AWS account the organization is bound to.

            - `type: optional "aws"`

              default: aws

            - `account_id: string`

            - `signed_principal: string`

              The AWS-signed ARN of the IAM principal that requested the token.

          - `Azure object`

            Asserting party: the Azure subscription the organization is bound to.

            - `type: optional "azure"`

              default: azure

            - `subscription_id: string`

          - `Gcp object`

            Asserting party: the GCP project the organization is bound to.

            - `type: optional "gcp"`

              default: gcp

            - `project_number: string`

          - `Oidc object`

            Asserting party: a customer-registered OIDC federation issuer.

            - `type: optional "oidc"`

              default: oidc

            - `issuer: optional string or null`

              The federation issuer's URL. Null when the presented credential failed verification.

        - `ip_address: optional string or null`

        - `subject: optional string or null`

          The provider's verified identifier for the caller; its form depends on the provider.

        - `user_agent: optional string or null`

      - `AttestedDeviceActor object`

        An attested mobile device authenticated via Apple App Attest.

        - `type: optional "attested_device_actor"`

          default: attested_device_actor

        - `external_client_id: string`

        - `kid_hash: string`

        - `ip_address: optional string or null`

        - `user_agent: optional string or null`

    - `claudeai_sso_enforced: boolean`

      Whether single sign-on is required on claude.ai after the change.

    - `console_sso_enforced: boolean`

      Whether single sign-on is required on the Console after the change.

    - `domain: string`

      The verified domain whose requirement changed.

    - `previous_claudeai_sso_enforced: boolean`

      Whether single sign-on was required on claude.ai before the change.

    - `previous_console_sso_enforced: boolean`

      Whether single sign-on was required on the Console before the change.

    - `id: optional string`

      Unique identifier for the activity e.g. 'activity_abcd1234'

    - `created_at: optional string`

      When this activity occurred.

      format: date-time

    - `idp_connection_ids: optional array of string`

      The identity provider connections (e.g. "idpc_01Ab...") the domain routes to at the time of the change, in the order they were added to the domain. Empty if it routes to none.

    - `organization_id: optional string or null`

      Organization ID this activity is associated with

    - `organization_uuid: optional string or null`

      Organization UUID where the activity occurred. Null when the activity is not tied to an organization (for example, login and logout events or calls to the Compliance API).

  - `OrgDomainSSORoutingUpdated object`

    A verified domain's single sign-on routing was saved or changed. Lists the identity provider connections the domain's users sign in through before and after; the two lists are the same when a save changed nothing.

    - `type: optional "org_domain_sso_routing_updated"`

      default: org_domain_sso_routing_updated

    - `actor: APIActor or UserActor or UnauthenticatedUserActor or 9 more`

      - `APIActor object`

        - `type: optional "api_actor"`

          default: api_actor

        - `api_key_id: string`

        - `ip_address: string`

        - `user_agent: string`

      - `UserActor object`

        - `type: optional "user_actor"`

          default: user_actor

        - `email_address: string`

          format: email

        - `ip_address: string`

        - `user_agent: string`

        - `user_id: string`

      - `UnauthenticatedUserActor object`

        - `type: optional "unauthenticated_user_actor"`

          default: unauthenticated_user_actor

        - `ip_address: string`

        - `user_agent: string`

        - `unauthenticated_email_address: optional string or null`

          format: email

      - `AnthropicActor object`

        - `type: optional "anthropic_actor"`

          default: anthropic_actor

        - `email_address: optional string or null`

          format: email

      - `SystemActor object`

        Automated background processing performed by Anthropic systems, acting
        without a user or customer credential.

        - `type: optional "system_actor"`

          default: system_actor

        - `service: optional string or null`

          Name of the automated process that performed the action, when known.

      - `AgentActor object`

        An agent acting under its own identity rather than a user's.

        - `type: optional "agent_actor"`

          default: agent_actor

        - `agent_id: string`

          The agent's ID, such as "cagt_01HX...".

      - `AdminAPIKeyActor object`

        - `type: optional "admin_api_key_actor"`

          default: admin_api_key_actor

        - `admin_api_key_id: string`

        - `ip_address: string`

        - `user_agent: string`

      - `ServiceAccountActor object`

        - `type: optional "service_account_actor"`

          default: service_account_actor

        - `ip_address: string`

        - `service_account_id: string`

        - `user_agent: string`

      - `ScimDirectorySyncActor object`

        - `type: optional "scim_directory_sync_actor"`

          default: scim_directory_sync_actor

        - `directory_id: string`

        - `workos_event_id: string`

        - `idp_connection_type: optional string or null`

      - `FederatedIdentityActor object`

        A federated external workload authenticated via a verified OIDC token.

        Carries the verified issuer, subject, and audience claims from the
        presented JWT.

        - `type: optional "federated_identity_actor"`

          default: federated_identity_actor

        - `issuer: string`

        - `subject: string`

        - `audience: optional array of string`

        - `ip_address: optional string or null`

        - `user_agent: optional string or null`

      - `FederatedActor object`

        An external identity asserted by a trusted provider — a cloud-provider
        gateway or a customer-registered federation issuer — acting without an
        Anthropic-provisioned account or service account.

        - `type: optional "federated_actor"`

          default: federated_actor

        - `provider: Aws or Azure or Gcp or Oidc`

          - `Aws object`

            Asserting party: the AWS account the organization is bound to.

            - `type: optional "aws"`

              default: aws

            - `account_id: string`

            - `signed_principal: string`

              The AWS-signed ARN of the IAM principal that requested the token.

          - `Azure object`

            Asserting party: the Azure subscription the organization is bound to.

            - `type: optional "azure"`

              default: azure

            - `subscription_id: string`

          - `Gcp object`

            Asserting party: the GCP project the organization is bound to.

            - `type: optional "gcp"`

              default: gcp

            - `project_number: string`

          - `Oidc object`

            Asserting party: a customer-registered OIDC federation issuer.

            - `type: optional "oidc"`

              default: oidc

            - `issuer: optional string or null`

              The federation issuer's URL. Null when the presented credential failed verification.

        - `ip_address: optional string or null`

        - `subject: optional string or null`

          The provider's verified identifier for the caller; its form depends on the provider.

        - `user_agent: optional string or null`

      - `AttestedDeviceActor object`

        An attested mobile device authenticated via Apple App Attest.

        - `type: optional "attested_device_actor"`

          default: attested_device_actor

        - `external_client_id: string`

        - `kid_hash: string`

        - `ip_address: optional string or null`

        - `user_agent: optional string or null`

    - `domain: string`

      The verified domain whose routing changed.

    - `id: optional string`

      Unique identifier for the activity e.g. 'activity_abcd1234'

    - `created_at: optional string`

      When this activity occurred.

      format: date-time

    - `idp_connection_ids: optional array of string`

      The identity provider connections (e.g. "idpc_01Ab...") the domain routes to after, in the order they were added to the domain. Empty if it routes to none.

    - `organization_id: optional string or null`

      Organization ID this activity is associated with

    - `organization_uuid: optional string or null`

      Organization UUID where the activity occurred. Null when the activity is not tied to an organization (for example, login and logout events or calls to the Compliance API).

    - `previous_idp_connection_ids: optional array of string`

      The identity provider connections (e.g. "idpc_01Ab...") the domain routed to before, in the order they were added to the domain. Empty if it routed to none.

  - `OrgDomainVerified object`

    Organization domain was verified.

    - `type: optional "org_domain_verified"`

      default: org_domain_verified

    - `actor: APIActor or UserActor or UnauthenticatedUserActor or 9 more`

      - `APIActor object`

        - `type: optional "api_actor"`

          default: api_actor

        - `api_key_id: string`

        - `ip_address: string`

        - `user_agent: string`

      - `UserActor object`

        - `type: optional "user_actor"`

          default: user_actor

        - `email_address: string`

          format: email

        - `ip_address: string`

        - `user_agent: string`

        - `user_id: string`

      - `UnauthenticatedUserActor object`

        - `type: optional "unauthenticated_user_actor"`

          default: unauthenticated_user_actor

        - `ip_address: string`

        - `user_agent: string`

        - `unauthenticated_email_address: optional string or null`

          format: email

      - `AnthropicActor object`

        - `type: optional "anthropic_actor"`

          default: anthropic_actor

        - `email_address: optional string or null`

          format: email

      - `SystemActor object`

        Automated background processing performed by Anthropic systems, acting
        without a user or customer credential.

        - `type: optional "system_actor"`

          default: system_actor

        - `service: optional string or null`

          Name of the automated process that performed the action, when known.

      - `AgentActor object`

        An agent acting under its own identity rather than a user's.

        - `type: optional "agent_actor"`

          default: agent_actor

        - `agent_id: string`

          The agent's ID, such as "cagt_01HX...".

      - `AdminAPIKeyActor object`

        - `type: optional "admin_api_key_actor"`

          default: admin_api_key_actor

        - `admin_api_key_id: string`

        - `ip_address: string`

        - `user_agent: string`

      - `ServiceAccountActor object`

        - `type: optional "service_account_actor"`

          default: service_account_actor

        - `ip_address: string`

        - `service_account_id: string`

        - `user_agent: string`

      - `ScimDirectorySyncActor object`

        - `type: optional "scim_directory_sync_actor"`

          default: scim_directory_sync_actor

        - `directory_id: string`

        - `workos_event_id: string`

        - `idp_connection_type: optional string or null`

      - `FederatedIdentityActor object`

        A federated external workload authenticated via a verified OIDC token.

        Carries the verified issuer, subject, and audience claims from the
        presented JWT.

        - `type: optional "federated_identity_actor"`

          default: federated_identity_actor

        - `issuer: string`

        - `subject: string`

        - `audience: optional array of string`

        - `ip_address: optional string or null`

        - `user_agent: optional string or null`

      - `FederatedActor object`

        An external identity asserted by a trusted provider — a cloud-provider
        gateway or a customer-registered federation issuer — acting without an
        Anthropic-provisioned account or service account.

        - `type: optional "federated_actor"`

          default: federated_actor

        - `provider: Aws or Azure or Gcp or Oidc`

          - `Aws object`

            Asserting party: the AWS account the organization is bound to.

            - `type: optional "aws"`

              default: aws

            - `account_id: string`

            - `signed_principal: string`

              The AWS-signed ARN of the IAM principal that requested the token.

          - `Azure object`

            Asserting party: the Azure subscription the organization is bound to.

            - `type: optional "azure"`

              default: azure

            - `subscription_id: string`

          - `Gcp object`

            Asserting party: the GCP project the organization is bound to.

            - `type: optional "gcp"`

              default: gcp

            - `project_number: string`

          - `Oidc object`

            Asserting party: a customer-registered OIDC federation issuer.

            - `type: optional "oidc"`

              default: oidc

            - `issuer: optional string or null`

              The federation issuer's URL. Null when the presented credential failed verification.

        - `ip_address: optional string or null`

        - `subject: optional string or null`

          The provider's verified identifier for the caller; its form depends on the provider.

        - `user_agent: optional string or null`

      - `AttestedDeviceActor object`

        An attested mobile device authenticated via Apple App Attest.

        - `type: optional "attested_device_actor"`

          default: attested_device_actor

        - `external_client_id: string`

        - `kid_hash: string`

        - `ip_address: optional string or null`

        - `user_agent: optional string or null`

    - `id: optional string`

      Unique identifier for the activity e.g. 'activity_abcd1234'

    - `created_at: optional string`

      When this activity occurred.

      format: date-time

    - `domain: optional string or null`

      The email domain that was verified for the organization, e.g. "example.com".

    - `organization_id: optional string or null`

      Organization ID this activity is associated with

    - `organization_uuid: optional string or null`

      Organization UUID where the activity occurred. Null when the activity is not tied to an organization (for example, login and logout events or calls to the Compliance API).

  - `OrgEntraTenantLinked object`

    A Microsoft Entra tenant was linked to the organization.

    - `type: optional "org_entra_tenant_linked"`

      default: org_entra_tenant_linked

    - `actor: APIActor or UserActor or UnauthenticatedUserActor or 9 more`

      - `APIActor object`

        - `type: optional "api_actor"`

          default: api_actor

        - `api_key_id: string`

        - `ip_address: string`

        - `user_agent: string`

      - `UserActor object`

        - `type: optional "user_actor"`

          default: user_actor

        - `email_address: string`

          format: email

        - `ip_address: string`

        - `user_agent: string`

        - `user_id: string`

      - `UnauthenticatedUserActor object`

        - `type: optional "unauthenticated_user_actor"`

          default: unauthenticated_user_actor

        - `ip_address: string`

        - `user_agent: string`

        - `unauthenticated_email_address: optional string or null`

          format: email

      - `AnthropicActor object`

        - `type: optional "anthropic_actor"`

          default: anthropic_actor

        - `email_address: optional string or null`

          format: email

      - `SystemActor object`

        Automated background processing performed by Anthropic systems, acting
        without a user or customer credential.

        - `type: optional "system_actor"`

          default: system_actor

        - `service: optional string or null`

          Name of the automated process that performed the action, when known.

      - `AgentActor object`

        An agent acting under its own identity rather than a user's.

        - `type: optional "agent_actor"`

          default: agent_actor

        - `agent_id: string`

          The agent's ID, such as "cagt_01HX...".

      - `AdminAPIKeyActor object`

        - `type: optional "admin_api_key_actor"`

          default: admin_api_key_actor

        - `admin_api_key_id: string`

        - `ip_address: string`

        - `user_agent: string`

      - `ServiceAccountActor object`

        - `type: optional "service_account_actor"`

          default: service_account_actor

        - `ip_address: string`

        - `service_account_id: string`

        - `user_agent: string`

      - `ScimDirectorySyncActor object`

        - `type: optional "scim_directory_sync_actor"`

          default: scim_directory_sync_actor

        - `directory_id: string`

        - `workos_event_id: string`

        - `idp_connection_type: optional string or null`

      - `FederatedIdentityActor object`

        A federated external workload authenticated via a verified OIDC token.

        Carries the verified issuer, subject, and audience claims from the
        presented JWT.

        - `type: optional "federated_identity_actor"`

          default: federated_identity_actor

        - `issuer: string`

        - `subject: string`

        - `audience: optional array of string`

        - `ip_address: optional string or null`

        - `user_agent: optional string or null`

      - `FederatedActor object`

        An external identity asserted by a trusted provider — a cloud-provider
        gateway or a customer-registered federation issuer — acting without an
        Anthropic-provisioned account or service account.

        - `type: optional "federated_actor"`

          default: federated_actor

        - `provider: Aws or Azure or Gcp or Oidc`

          - `Aws object`

            Asserting party: the AWS account the organization is bound to.

            - `type: optional "aws"`

              default: aws

            - `account_id: string`

            - `signed_principal: string`

              The AWS-signed ARN of the IAM principal that requested the token.

          - `Azure object`

            Asserting party: the Azure subscription the organization is bound to.

            - `type: optional "azure"`

              default: azure

            - `subscription_id: string`

          - `Gcp object`

            Asserting party: the GCP project the organization is bound to.

            - `type: optional "gcp"`

              default: gcp

            - `project_number: string`

          - `Oidc object`

            Asserting party: a customer-registered OIDC federation issuer.

            - `type: optional "oidc"`

              default: oidc

            - `issuer: optional string or null`

              The federation issuer's URL. Null when the presented credential failed verification.

        - `ip_address: optional string or null`

        - `subject: optional string or null`

          The provider's verified identifier for the caller; its form depends on the provider.

        - `user_agent: optional string or null`

      - `AttestedDeviceActor object`

        An attested mobile device authenticated via Apple App Attest.

        - `type: optional "attested_device_actor"`

          default: attested_device_actor

        - `external_client_id: string`

        - `kid_hash: string`

        - `ip_address: optional string or null`

        - `user_agent: optional string or null`

    - `entra_tenant_id: string`

      Directory (tenant) ID of the Microsoft Entra tenant that was linked.

    - `id: optional string`

      Unique identifier for the activity e.g. 'activity_abcd1234'

    - `created_at: optional string`

      When this activity occurred.

      format: date-time

    - `organization_id: optional string or null`

      Organization ID this activity is associated with

    - `organization_uuid: optional string or null`

      Organization UUID where the activity occurred. Null when the activity is not tied to an organization (for example, login and logout events or calls to the Compliance API).

  - `OrgEntraTenantUnlinked object`

    A Microsoft Entra tenant was unlinked from the organization.

    - `type: optional "org_entra_tenant_unlinked"`

      default: org_entra_tenant_unlinked

    - `actor: APIActor or UserActor or UnauthenticatedUserActor or 9 more`

      - `APIActor object`

        - `type: optional "api_actor"`

          default: api_actor

        - `api_key_id: string`

        - `ip_address: string`

        - `user_agent: string`

      - `UserActor object`

        - `type: optional "user_actor"`

          default: user_actor

        - `email_address: string`

          format: email

        - `ip_address: string`

        - `user_agent: string`

        - `user_id: string`

      - `UnauthenticatedUserActor object`

        - `type: optional "unauthenticated_user_actor"`

          default: unauthenticated_user_actor

        - `ip_address: string`

        - `user_agent: string`

        - `unauthenticated_email_address: optional string or null`

          format: email

      - `AnthropicActor object`

        - `type: optional "anthropic_actor"`

          default: anthropic_actor

        - `email_address: optional string or null`

          format: email

      - `SystemActor object`

        Automated background processing performed by Anthropic systems, acting
        without a user or customer credential.

        - `type: optional "system_actor"`

          default: system_actor

        - `service: optional string or null`

          Name of the automated process that performed the action, when known.

      - `AgentActor object`

        An agent acting under its own identity rather than a user's.

        - `type: optional "agent_actor"`

          default: agent_actor

        - `agent_id: string`

          The agent's ID, such as "cagt_01HX...".

      - `AdminAPIKeyActor object`

        - `type: optional "admin_api_key_actor"`

          default: admin_api_key_actor

        - `admin_api_key_id: string`

        - `ip_address: string`

        - `user_agent: string`

      - `ServiceAccountActor object`

        - `type: optional "service_account_actor"`

          default: service_account_actor

        - `ip_address: string`

        - `service_account_id: string`

        - `user_agent: string`

      - `ScimDirectorySyncActor object`

        - `type: optional "scim_directory_sync_actor"`

          default: scim_directory_sync_actor

        - `directory_id: string`

        - `workos_event_id: string`

        - `idp_connection_type: optional string or null`

      - `FederatedIdentityActor object`

        A federated external workload authenticated via a verified OIDC token.

        Carries the verified issuer, subject, and audience claims from the
        presented JWT.

        - `type: optional "federated_identity_actor"`

          default: federated_identity_actor

        - `issuer: string`

        - `subject: string`

        - `audience: optional array of string`

        - `ip_address: optional string or null`

        - `user_agent: optional string or null`

      - `FederatedActor object`

        An external identity asserted by a trusted provider — a cloud-provider
        gateway or a customer-registered federation issuer — acting without an
        Anthropic-provisioned account or service account.

        - `type: optional "federated_actor"`

          default: federated_actor

        - `provider: Aws or Azure or Gcp or Oidc`

          - `Aws object`

            Asserting party: the AWS account the organization is bound to.

            - `type: optional "aws"`

              default: aws

            - `account_id: string`

            - `signed_principal: string`

              The AWS-signed ARN of the IAM principal that requested the token.

          - `Azure object`

            Asserting party: the Azure subscription the organization is bound to.

            - `type: optional "azure"`

              default: azure

            - `subscription_id: string`

          - `Gcp object`

            Asserting party: the GCP project the organization is bound to.

            - `type: optional "gcp"`

              default: gcp

            - `project_number: string`

          - `Oidc object`

            Asserting party: a customer-registered OIDC federation issuer.

            - `type: optional "oidc"`

              default: oidc

            - `issuer: optional string or null`

              The federation issuer's URL. Null when the presented credential failed verification.

        - `ip_address: optional string or null`

        - `subject: optional string or null`

          The provider's verified identifier for the caller; its form depends on the provider.

        - `user_agent: optional string or null`

      - `AttestedDeviceActor object`

        An attested mobile device authenticated via Apple App Attest.

        - `type: optional "attested_device_actor"`

          default: attested_device_actor

        - `external_client_id: string`

        - `kid_hash: string`

        - `ip_address: optional string or null`

        - `user_agent: optional string or null`

    - `entra_tenant_id: string`

      Directory (tenant) ID of the Microsoft Entra tenant that was unlinked.

    - `id: optional string`

      Unique identifier for the activity e.g. 'activity_abcd1234'

    - `created_at: optional string`

      When this activity occurred.

      format: date-time

    - `organization_id: optional string or null`

      Organization ID this activity is associated with

    - `organization_uuid: optional string or null`

      Organization UUID where the activity occurred. Null when the activity is not tied to an organization (for example, login and logout events or calls to the Compliance API).

  - `OrgExternalKeyCreated object`

    A CMEK external key config was created.

    - `type: optional "org_external_key_created"`

      default: org_external_key_created

    - `actor: APIActor or UserActor or UnauthenticatedUserActor or 9 more`

      - `APIActor object`

        - `type: optional "api_actor"`

          default: api_actor

        - `api_key_id: string`

        - `ip_address: string`

        - `user_agent: string`

      - `UserActor object`

        - `type: optional "user_actor"`

          default: user_actor

        - `email_address: string`

          format: email

        - `ip_address: string`

        - `user_agent: string`

        - `user_id: string`

      - `UnauthenticatedUserActor object`

        - `type: optional "unauthenticated_user_actor"`

          default: unauthenticated_user_actor

        - `ip_address: string`

        - `user_agent: string`

        - `unauthenticated_email_address: optional string or null`

          format: email

      - `AnthropicActor object`

        - `type: optional "anthropic_actor"`

          default: anthropic_actor

        - `email_address: optional string or null`

          format: email

      - `SystemActor object`

        Automated background processing performed by Anthropic systems, acting
        without a user or customer credential.

        - `type: optional "system_actor"`

          default: system_actor

        - `service: optional string or null`

          Name of the automated process that performed the action, when known.

      - `AgentActor object`

        An agent acting under its own identity rather than a user's.

        - `type: optional "agent_actor"`

          default: agent_actor

        - `agent_id: string`

          The agent's ID, such as "cagt_01HX...".

      - `AdminAPIKeyActor object`

        - `type: optional "admin_api_key_actor"`

          default: admin_api_key_actor

        - `admin_api_key_id: string`

        - `ip_address: string`

        - `user_agent: string`

      - `ServiceAccountActor object`

        - `type: optional "service_account_actor"`

          default: service_account_actor

        - `ip_address: string`

        - `service_account_id: string`

        - `user_agent: string`

      - `ScimDirectorySyncActor object`

        - `type: optional "scim_directory_sync_actor"`

          default: scim_directory_sync_actor

        - `directory_id: string`

        - `workos_event_id: string`

        - `idp_connection_type: optional string or null`

      - `FederatedIdentityActor object`

        A federated external workload authenticated via a verified OIDC token.

        Carries the verified issuer, subject, and audience claims from the
        presented JWT.

        - `type: optional "federated_identity_actor"`

          default: federated_identity_actor

        - `issuer: string`

        - `subject: string`

        - `audience: optional array of string`

        - `ip_address: optional string or null`

        - `user_agent: optional string or null`

      - `FederatedActor object`

        An external identity asserted by a trusted provider — a cloud-provider
        gateway or a customer-registered federation issuer — acting without an
        Anthropic-provisioned account or service account.

        - `type: optional "federated_actor"`

          default: federated_actor

        - `provider: Aws or Azure or Gcp or Oidc`

          - `Aws object`

            Asserting party: the AWS account the organization is bound to.

            - `type: optional "aws"`

              default: aws

            - `account_id: string`

            - `signed_principal: string`

              The AWS-signed ARN of the IAM principal that requested the token.

          - `Azure object`

            Asserting party: the Azure subscription the organization is bound to.

            - `type: optional "azure"`

              default: azure

            - `subscription_id: string`

          - `Gcp object`

            Asserting party: the GCP project the organization is bound to.

            - `type: optional "gcp"`

              default: gcp

            - `project_number: string`

          - `Oidc object`

            Asserting party: a customer-registered OIDC federation issuer.

            - `type: optional "oidc"`

              default: oidc

            - `issuer: optional string or null`

              The federation issuer's URL. Null when the presented credential failed verification.

        - `ip_address: optional string or null`

        - `subject: optional string or null`

          The provider's verified identifier for the caller; its form depends on the provider.

        - `user_agent: optional string or null`

      - `AttestedDeviceActor object`

        An attested mobile device authenticated via Apple App Attest.

        - `type: optional "attested_device_actor"`

          default: attested_device_actor

        - `external_client_id: string`

        - `kid_hash: string`

        - `ip_address: optional string or null`

        - `user_agent: optional string or null`

    - `external_key_id: string`

      Tagged ID of the created external key config

    - `provider: "aws" or "azure" or "gcp" or "unspecified"`

      KMS provider backing the key

      - `"aws"`

      - `"azure"`

      - `"gcp"`

      - `"unspecified"`

    - `id: optional string`

      Unique identifier for the activity e.g. 'activity_abcd1234'

    - `created_at: optional string`

      When this activity occurred.

      format: date-time

    - `organization_id: optional string or null`

      Organization ID this activity is associated with

    - `organization_uuid: optional string or null`

      Organization UUID where the activity occurred. Null when the activity is not tied to an organization (for example, login and logout events or calls to the Compliance API).

    - `user_profile_id: optional string or null`

      Tagged ID of the user profile the key is bound to; null when it is not bound to one

  - `OrgExternalKeyDeleted object`

    A CMEK external key config was deleted.

    - `type: optional "org_external_key_deleted"`

      default: org_external_key_deleted

    - `actor: APIActor or UserActor or UnauthenticatedUserActor or 9 more`

      - `APIActor object`

        - `type: optional "api_actor"`

          default: api_actor

        - `api_key_id: string`

        - `ip_address: string`

        - `user_agent: string`

      - `UserActor object`

        - `type: optional "user_actor"`

          default: user_actor

        - `email_address: string`

          format: email

        - `ip_address: string`

        - `user_agent: string`

        - `user_id: string`

      - `UnauthenticatedUserActor object`

        - `type: optional "unauthenticated_user_actor"`

          default: unauthenticated_user_actor

        - `ip_address: string`

        - `user_agent: string`

        - `unauthenticated_email_address: optional string or null`

          format: email

      - `AnthropicActor object`

        - `type: optional "anthropic_actor"`

          default: anthropic_actor

        - `email_address: optional string or null`

          format: email

      - `SystemActor object`

        Automated background processing performed by Anthropic systems, acting
        without a user or customer credential.

        - `type: optional "system_actor"`

          default: system_actor

        - `service: optional string or null`

          Name of the automated process that performed the action, when known.

      - `AgentActor object`

        An agent acting under its own identity rather than a user's.

        - `type: optional "agent_actor"`

          default: agent_actor

        - `agent_id: string`

          The agent's ID, such as "cagt_01HX...".

      - `AdminAPIKeyActor object`

        - `type: optional "admin_api_key_actor"`

          default: admin_api_key_actor

        - `admin_api_key_id: string`

        - `ip_address: string`

        - `user_agent: string`

      - `ServiceAccountActor object`

        - `type: optional "service_account_actor"`

          default: service_account_actor

        - `ip_address: string`

        - `service_account_id: string`

        - `user_agent: string`

      - `ScimDirectorySyncActor object`

        - `type: optional "scim_directory_sync_actor"`

          default: scim_directory_sync_actor

        - `directory_id: string`

        - `workos_event_id: string`

        - `idp_connection_type: optional string or null`

      - `FederatedIdentityActor object`

        A federated external workload authenticated via a verified OIDC token.

        Carries the verified issuer, subject, and audience claims from the
        presented JWT.

        - `type: optional "federated_identity_actor"`

          default: federated_identity_actor

        - `issuer: string`

        - `subject: string`

        - `audience: optional array of string`

        - `ip_address: optional string or null`

        - `user_agent: optional string or null`

      - `FederatedActor object`

        An external identity asserted by a trusted provider — a cloud-provider
        gateway or a customer-registered federation issuer — acting without an
        Anthropic-provisioned account or service account.

        - `type: optional "federated_actor"`

          default: federated_actor

        - `provider: Aws or Azure or Gcp or Oidc`

          - `Aws object`

            Asserting party: the AWS account the organization is bound to.

            - `type: optional "aws"`

              default: aws

            - `account_id: string`

            - `signed_principal: string`

              The AWS-signed ARN of the IAM principal that requested the token.

          - `Azure object`

            Asserting party: the Azure subscription the organization is bound to.

            - `type: optional "azure"`

              default: azure

            - `subscription_id: string`

          - `Gcp object`

            Asserting party: the GCP project the organization is bound to.

            - `type: optional "gcp"`

              default: gcp

            - `project_number: string`

          - `Oidc object`

            Asserting party: a customer-registered OIDC federation issuer.

            - `type: optional "oidc"`

              default: oidc

            - `issuer: optional string or null`

              The federation issuer's URL. Null when the presented credential failed verification.

        - `ip_address: optional string or null`

        - `subject: optional string or null`

          The provider's verified identifier for the caller; its form depends on the provider.

        - `user_agent: optional string or null`

      - `AttestedDeviceActor object`

        An attested mobile device authenticated via Apple App Attest.

        - `type: optional "attested_device_actor"`

          default: attested_device_actor

        - `external_client_id: string`

        - `kid_hash: string`

        - `ip_address: optional string or null`

        - `user_agent: optional string or null`

    - `external_key_id: string`

      Tagged ID of the deleted external key config

    - `id: optional string`

      Unique identifier for the activity e.g. 'activity_abcd1234'

    - `created_at: optional string`

      When this activity occurred.

      format: date-time

    - `organization_id: optional string or null`

      Organization ID this activity is associated with

    - `organization_uuid: optional string or null`

      Organization UUID where the activity occurred. Null when the activity is not tied to an organization (for example, login and logout events or calls to the Compliance API).

  - `OrgExternalKeyUpdated object`

    A CMEK external key config was updated.

    - `type: optional "org_external_key_updated"`

      default: org_external_key_updated

    - `actor: APIActor or UserActor or UnauthenticatedUserActor or 9 more`

      - `APIActor object`

        - `type: optional "api_actor"`

          default: api_actor

        - `api_key_id: string`

        - `ip_address: string`

        - `user_agent: string`

      - `UserActor object`

        - `type: optional "user_actor"`

          default: user_actor

        - `email_address: string`

          format: email

        - `ip_address: string`

        - `user_agent: string`

        - `user_id: string`

      - `UnauthenticatedUserActor object`

        - `type: optional "unauthenticated_user_actor"`

          default: unauthenticated_user_actor

        - `ip_address: string`

        - `user_agent: string`

        - `unauthenticated_email_address: optional string or null`

          format: email

      - `AnthropicActor object`

        - `type: optional "anthropic_actor"`

          default: anthropic_actor

        - `email_address: optional string or null`

          format: email

      - `SystemActor object`

        Automated background processing performed by Anthropic systems, acting
        without a user or customer credential.

        - `type: optional "system_actor"`

          default: system_actor

        - `service: optional string or null`

          Name of the automated process that performed the action, when known.

      - `AgentActor object`

        An agent acting under its own identity rather than a user's.

        - `type: optional "agent_actor"`

          default: agent_actor

        - `agent_id: string`

          The agent's ID, such as "cagt_01HX...".

      - `AdminAPIKeyActor object`

        - `type: optional "admin_api_key_actor"`

          default: admin_api_key_actor

        - `admin_api_key_id: string`

        - `ip_address: string`

        - `user_agent: string`

      - `ServiceAccountActor object`

        - `type: optional "service_account_actor"`

          default: service_account_actor

        - `ip_address: string`

        - `service_account_id: string`

        - `user_agent: string`

      - `ScimDirectorySyncActor object`

        - `type: optional "scim_directory_sync_actor"`

          default: scim_directory_sync_actor

        - `directory_id: string`

        - `workos_event_id: string`

        - `idp_connection_type: optional string or null`

      - `FederatedIdentityActor object`

        A federated external workload authenticated via a verified OIDC token.

        Carries the verified issuer, subject, and audience claims from the
        presented JWT.

        - `type: optional "federated_identity_actor"`

          default: federated_identity_actor

        - `issuer: string`

        - `subject: string`

        - `audience: optional array of string`

        - `ip_address: optional string or null`

        - `user_agent: optional string or null`

      - `FederatedActor object`

        An external identity asserted by a trusted provider — a cloud-provider
        gateway or a customer-registered federation issuer — acting without an
        Anthropic-provisioned account or service account.

        - `type: optional "federated_actor"`

          default: federated_actor

        - `provider: Aws or Azure or Gcp or Oidc`

          - `Aws object`

            Asserting party: the AWS account the organization is bound to.

            - `type: optional "aws"`

              default: aws

            - `account_id: string`

            - `signed_principal: string`

              The AWS-signed ARN of the IAM principal that requested the token.

          - `Azure object`

            Asserting party: the Azure subscription the organization is bound to.

            - `type: optional "azure"`

              default: azure

            - `subscription_id: string`

          - `Gcp object`

            Asserting party: the GCP project the organization is bound to.

            - `type: optional "gcp"`

              default: gcp

            - `project_number: string`

          - `Oidc object`

            Asserting party: a customer-registered OIDC federation issuer.

            - `type: optional "oidc"`

              default: oidc

            - `issuer: optional string or null`

              The federation issuer's URL. Null when the presented credential failed verification.

        - `ip_address: optional string or null`

        - `subject: optional string or null`

          The provider's verified identifier for the caller; its form depends on the provider.

        - `user_agent: optional string or null`

      - `AttestedDeviceActor object`

        An attested mobile device authenticated via Apple App Attest.

        - `type: optional "attested_device_actor"`

          default: attested_device_actor

        - `external_client_id: string`

        - `kid_hash: string`

        - `ip_address: optional string or null`

        - `user_agent: optional string or null`

    - `external_key_id: string`

      Tagged ID of the updated external key config

    - `id: optional string`

      Unique identifier for the activity e.g. 'activity_abcd1234'

    - `created_at: optional string`

      When this activity occurred.

      format: date-time

    - `organization_id: optional string or null`

      Organization ID this activity is associated with

    - `organization_uuid: optional string or null`

      Organization UUID where the activity occurred. Null when the activity is not tied to an organization (for example, login and logout events or calls to the Compliance API).

    - `updates: optional array of object`

      The field-level changes applied in this update

      - `type: "display_name" or "geo" or "provider_config" or "unspecified"`

        The external key config field that changed

        - `"display_name"`

        - `"geo"`

        - `"provider_config"`

        - `"unspecified"`

      - `current_value: string`

        Field value immediately after this change

      - `previous_value: string`

        Field value immediately before this change

  - `OrgExternalKeyValidated object`

    A CMEK external key config was validated against the customer's KMS.

    - `type: optional "org_external_key_validated"`

      default: org_external_key_validated

    - `actor: APIActor or UserActor or UnauthenticatedUserActor or 9 more`

      - `APIActor object`

        - `type: optional "api_actor"`

          default: api_actor

        - `api_key_id: string`

        - `ip_address: string`

        - `user_agent: string`

      - `UserActor object`

        - `type: optional "user_actor"`

          default: user_actor

        - `email_address: string`

          format: email

        - `ip_address: string`

        - `user_agent: string`

        - `user_id: string`

      - `UnauthenticatedUserActor object`

        - `type: optional "unauthenticated_user_actor"`

          default: unauthenticated_user_actor

        - `ip_address: string`

        - `user_agent: string`

        - `unauthenticated_email_address: optional string or null`

          format: email

      - `AnthropicActor object`

        - `type: optional "anthropic_actor"`

          default: anthropic_actor

        - `email_address: optional string or null`

          format: email

      - `SystemActor object`

        Automated background processing performed by Anthropic systems, acting
        without a user or customer credential.

        - `type: optional "system_actor"`

          default: system_actor

        - `service: optional string or null`

          Name of the automated process that performed the action, when known.

      - `AgentActor object`

        An agent acting under its own identity rather than a user's.

        - `type: optional "agent_actor"`

          default: agent_actor

        - `agent_id: string`

          The agent's ID, such as "cagt_01HX...".

      - `AdminAPIKeyActor object`

        - `type: optional "admin_api_key_actor"`

          default: admin_api_key_actor

        - `admin_api_key_id: string`

        - `ip_address: string`

        - `user_agent: string`

      - `ServiceAccountActor object`

        - `type: optional "service_account_actor"`

          default: service_account_actor

        - `ip_address: string`

        - `service_account_id: string`

        - `user_agent: string`

      - `ScimDirectorySyncActor object`

        - `type: optional "scim_directory_sync_actor"`

          default: scim_directory_sync_actor

        - `directory_id: string`

        - `workos_event_id: string`

        - `idp_connection_type: optional string or null`

      - `FederatedIdentityActor object`

        A federated external workload authenticated via a verified OIDC token.

        Carries the verified issuer, subject, and audience claims from the
        presented JWT.

        - `type: optional "federated_identity_actor"`

          default: federated_identity_actor

        - `issuer: string`

        - `subject: string`

        - `audience: optional array of string`

        - `ip_address: optional string or null`

        - `user_agent: optional string or null`

      - `FederatedActor object`

        An external identity asserted by a trusted provider — a cloud-provider
        gateway or a customer-registered federation issuer — acting without an
        Anthropic-provisioned account or service account.

        - `type: optional "federated_actor"`

          default: federated_actor

        - `provider: Aws or Azure or Gcp or Oidc`

          - `Aws object`

            Asserting party: the AWS account the organization is bound to.

            - `type: optional "aws"`

              default: aws

            - `account_id: string`

            - `signed_principal: string`

              The AWS-signed ARN of the IAM principal that requested the token.

          - `Azure object`

            Asserting party: the Azure subscription the organization is bound to.

            - `type: optional "azure"`

              default: azure

            - `subscription_id: string`

          - `Gcp object`

            Asserting party: the GCP project the organization is bound to.

            - `type: optional "gcp"`

              default: gcp

            - `project_number: string`

          - `Oidc object`

            Asserting party: a customer-registered OIDC federation issuer.

            - `type: optional "oidc"`

              default: oidc

            - `issuer: optional string or null`

              The federation issuer's URL. Null when the presented credential failed verification.

        - `ip_address: optional string or null`

        - `subject: optional string or null`

          The provider's verified identifier for the caller; its form depends on the provider.

        - `user_agent: optional string or null`

      - `AttestedDeviceActor object`

        An attested mobile device authenticated via Apple App Attest.

        - `type: optional "attested_device_actor"`

          default: attested_device_actor

        - `external_client_id: string`

        - `kid_hash: string`

        - `ip_address: optional string or null`

        - `user_agent: optional string or null`

    - `external_key_id: string`

      Tagged ID of the validated external key config

    - `validation_result: "failure" or "success" or "unspecified"`

      Outcome of the encrypt/decrypt roundtrip

      - `"failure"`

      - `"success"`

      - `"unspecified"`

    - `id: optional string`

      Unique identifier for the activity e.g. 'activity_abcd1234'

    - `created_at: optional string`

      When this activity occurred.

      format: date-time

    - `organization_id: optional string or null`

      Organization ID this activity is associated with

    - `organization_uuid: optional string or null`

      Organization UUID where the activity occurred. Null when the activity is not tied to an organization (for example, login and logout events or calls to the Compliance API).

  - `OrgExternalStorageActivated object`

    An organization activated its External Storage after the storage passed verification.

    - `type: optional "org_external_storage_activated"`

      default: org_external_storage_activated

    - `actor: APIActor or UserActor or UnauthenticatedUserActor or 9 more`

      - `APIActor object`

        - `type: optional "api_actor"`

          default: api_actor

        - `api_key_id: string`

        - `ip_address: string`

        - `user_agent: string`

      - `UserActor object`

        - `type: optional "user_actor"`

          default: user_actor

        - `email_address: string`

          format: email

        - `ip_address: string`

        - `user_agent: string`

        - `user_id: string`

      - `UnauthenticatedUserActor object`

        - `type: optional "unauthenticated_user_actor"`

          default: unauthenticated_user_actor

        - `ip_address: string`

        - `user_agent: string`

        - `unauthenticated_email_address: optional string or null`

          format: email

      - `AnthropicActor object`

        - `type: optional "anthropic_actor"`

          default: anthropic_actor

        - `email_address: optional string or null`

          format: email

      - `SystemActor object`

        Automated background processing performed by Anthropic systems, acting
        without a user or customer credential.

        - `type: optional "system_actor"`

          default: system_actor

        - `service: optional string or null`

          Name of the automated process that performed the action, when known.

      - `AgentActor object`

        An agent acting under its own identity rather than a user's.

        - `type: optional "agent_actor"`

          default: agent_actor

        - `agent_id: string`

          The agent's ID, such as "cagt_01HX...".

      - `AdminAPIKeyActor object`

        - `type: optional "admin_api_key_actor"`

          default: admin_api_key_actor

        - `admin_api_key_id: string`

        - `ip_address: string`

        - `user_agent: string`

      - `ServiceAccountActor object`

        - `type: optional "service_account_actor"`

          default: service_account_actor

        - `ip_address: string`

        - `service_account_id: string`

        - `user_agent: string`

      - `ScimDirectorySyncActor object`

        - `type: optional "scim_directory_sync_actor"`

          default: scim_directory_sync_actor

        - `directory_id: string`

        - `workos_event_id: string`

        - `idp_connection_type: optional string or null`

      - `FederatedIdentityActor object`

        A federated external workload authenticated via a verified OIDC token.

        Carries the verified issuer, subject, and audience claims from the
        presented JWT.

        - `type: optional "federated_identity_actor"`

          default: federated_identity_actor

        - `issuer: string`

        - `subject: string`

        - `audience: optional array of string`

        - `ip_address: optional string or null`

        - `user_agent: optional string or null`

      - `FederatedActor object`

        An external identity asserted by a trusted provider — a cloud-provider
        gateway or a customer-registered federation issuer — acting without an
        Anthropic-provisioned account or service account.

        - `type: optional "federated_actor"`

          default: federated_actor

        - `provider: Aws or Azure or Gcp or Oidc`

          - `Aws object`

            Asserting party: the AWS account the organization is bound to.

            - `type: optional "aws"`

              default: aws

            - `account_id: string`

            - `signed_principal: string`

              The AWS-signed ARN of the IAM principal that requested the token.

          - `Azure object`

            Asserting party: the Azure subscription the organization is bound to.

            - `type: optional "azure"`

              default: azure

            - `subscription_id: string`

          - `Gcp object`

            Asserting party: the GCP project the organization is bound to.

            - `type: optional "gcp"`

              default: gcp

            - `project_number: string`

          - `Oidc object`

            Asserting party: a customer-registered OIDC federation issuer.

            - `type: optional "oidc"`

              default: oidc

            - `issuer: optional string or null`

              The federation issuer's URL. Null when the presented credential failed verification.

        - `ip_address: optional string or null`

        - `subject: optional string or null`

          The provider's verified identifier for the caller; its form depends on the provider.

        - `user_agent: optional string or null`

      - `AttestedDeviceActor object`

        An attested mobile device authenticated via Apple App Attest.

        - `type: optional "attested_device_actor"`

          default: attested_device_actor

        - `external_client_id: string`

        - `kid_hash: string`

        - `ip_address: optional string or null`

        - `user_agent: optional string or null`

    - `external_storage_id: string`

      Tagged ID of the activated External Storage

    - `id: optional string`

      Unique identifier for the activity e.g. 'activity_abcd1234'

    - `created_at: optional string`

      When this activity occurred.

      format: date-time

    - `organization_id: optional string or null`

      Organization ID this activity is associated with

    - `organization_uuid: optional string or null`

      Organization UUID where the activity occurred. Null when the activity is not tied to an organization (for example, login and logout events or calls to the Compliance API).

  - `OrgExternalStorageCreated object`

    An organization registered a storage bucket it owns as External Storage.

    - `type: optional "org_external_storage_created"`

      default: org_external_storage_created

    - `actor: APIActor or UserActor or UnauthenticatedUserActor or 9 more`

      - `APIActor object`

        - `type: optional "api_actor"`

          default: api_actor

        - `api_key_id: string`

        - `ip_address: string`

        - `user_agent: string`

      - `UserActor object`

        - `type: optional "user_actor"`

          default: user_actor

        - `email_address: string`

          format: email

        - `ip_address: string`

        - `user_agent: string`

        - `user_id: string`

      - `UnauthenticatedUserActor object`

        - `type: optional "unauthenticated_user_actor"`

          default: unauthenticated_user_actor

        - `ip_address: string`

        - `user_agent: string`

        - `unauthenticated_email_address: optional string or null`

          format: email

      - `AnthropicActor object`

        - `type: optional "anthropic_actor"`

          default: anthropic_actor

        - `email_address: optional string or null`

          format: email

      - `SystemActor object`

        Automated background processing performed by Anthropic systems, acting
        without a user or customer credential.

        - `type: optional "system_actor"`

          default: system_actor

        - `service: optional string or null`

          Name of the automated process that performed the action, when known.

      - `AgentActor object`

        An agent acting under its own identity rather than a user's.

        - `type: optional "agent_actor"`

          default: agent_actor

        - `agent_id: string`

          The agent's ID, such as "cagt_01HX...".

      - `AdminAPIKeyActor object`

        - `type: optional "admin_api_key_actor"`

          default: admin_api_key_actor

        - `admin_api_key_id: string`

        - `ip_address: string`

        - `user_agent: string`

      - `ServiceAccountActor object`

        - `type: optional "service_account_actor"`

          default: service_account_actor

        - `ip_address: string`

        - `service_account_id: string`

        - `user_agent: string`

      - `ScimDirectorySyncActor object`

        - `type: optional "scim_directory_sync_actor"`

          default: scim_directory_sync_actor

        - `directory_id: string`

        - `workos_event_id: string`

        - `idp_connection_type: optional string or null`

      - `FederatedIdentityActor object`

        A federated external workload authenticated via a verified OIDC token.

        Carries the verified issuer, subject, and audience claims from the
        presented JWT.

        - `type: optional "federated_identity_actor"`

          default: federated_identity_actor

        - `issuer: string`

        - `subject: string`

        - `audience: optional array of string`

        - `ip_address: optional string or null`

        - `user_agent: optional string or null`

      - `FederatedActor object`

        An external identity asserted by a trusted provider — a cloud-provider
        gateway or a customer-registered federation issuer — acting without an
        Anthropic-provisioned account or service account.

        - `type: optional "federated_actor"`

          default: federated_actor

        - `provider: Aws or Azure or Gcp or Oidc`

          - `Aws object`

            Asserting party: the AWS account the organization is bound to.

            - `type: optional "aws"`

              default: aws

            - `account_id: string`

            - `signed_principal: string`

              The AWS-signed ARN of the IAM principal that requested the token.

          - `Azure object`

            Asserting party: the Azure subscription the organization is bound to.

            - `type: optional "azure"`

              default: azure

            - `subscription_id: string`

          - `Gcp object`

            Asserting party: the GCP project the organization is bound to.

            - `type: optional "gcp"`

              default: gcp

            - `project_number: string`

          - `Oidc object`

            Asserting party: a customer-registered OIDC federation issuer.

            - `type: optional "oidc"`

              default: oidc

            - `issuer: optional string or null`

              The federation issuer's URL. Null when the presented credential failed verification.

        - `ip_address: optional string or null`

        - `subject: optional string or null`

          The provider's verified identifier for the caller; its form depends on the provider.

        - `user_agent: optional string or null`

      - `AttestedDeviceActor object`

        An attested mobile device authenticated via Apple App Attest.

        - `type: optional "attested_device_actor"`

          default: attested_device_actor

        - `external_client_id: string`

        - `kid_hash: string`

        - `ip_address: optional string or null`

        - `user_agent: optional string or null`

    - `external_storage_id: string`

      Tagged ID of the created External Storage

    - `provider_config: Aws or Gcp`

      The bucket's cloud provider and its settings there

      - `Aws object`

        An Amazon S3 bucket registered as External Storage.

        - `type: optional "aws"`

          default: aws

        - `account_id: string`

          ID of the AWS account that owns the bucket

        - `bucket_name: string`

          Name of the storage bucket

        - `region: string`

          AWS region of the bucket

      - `Gcp object`

        A Google Cloud Storage bucket registered as External Storage.

        - `type: optional "gcp"`

          default: gcp

        - `bucket_name: string`

          Name of the storage bucket

        - `project_number: string`

          Project number of the Google Cloud project that holds the bucket

        - `region: string`

          Google Cloud region of the bucket

    - `id: optional string`

      Unique identifier for the activity e.g. 'activity_abcd1234'

    - `created_at: optional string`

      When this activity occurred.

      format: date-time

    - `display_name: optional string or null`

      Display name of the External Storage; absent when none was set

    - `organization_id: optional string or null`

      Organization ID this activity is associated with

    - `organization_uuid: optional string or null`

      Organization UUID where the activity occurred. Null when the activity is not tied to an organization (for example, login and logout events or calls to the Compliance API).

    - `user_profile_id: optional string or null`

      Tagged ID of the user profile the External Storage is bound to; absent when it is not bound to one

  - `OrgExternalStorageDeleted object`

    An organization deleted its External Storage.

    - `type: optional "org_external_storage_deleted"`

      default: org_external_storage_deleted

    - `actor: APIActor or UserActor or UnauthenticatedUserActor or 9 more`

      - `APIActor object`

        - `type: optional "api_actor"`

          default: api_actor

        - `api_key_id: string`

        - `ip_address: string`

        - `user_agent: string`

      - `UserActor object`

        - `type: optional "user_actor"`

          default: user_actor

        - `email_address: string`

          format: email

        - `ip_address: string`

        - `user_agent: string`

        - `user_id: string`

      - `UnauthenticatedUserActor object`

        - `type: optional "unauthenticated_user_actor"`

          default: unauthenticated_user_actor

        - `ip_address: string`

        - `user_agent: string`

        - `unauthenticated_email_address: optional string or null`

          format: email

      - `AnthropicActor object`

        - `type: optional "anthropic_actor"`

          default: anthropic_actor

        - `email_address: optional string or null`

          format: email

      - `SystemActor object`

        Automated background processing performed by Anthropic systems, acting
        without a user or customer credential.

        - `type: optional "system_actor"`

          default: system_actor

        - `service: optional string or null`

          Name of the automated process that performed the action, when known.

      - `AgentActor object`

        An agent acting under its own identity rather than a user's.

        - `type: optional "agent_actor"`

          default: agent_actor

        - `agent_id: string`

          The agent's ID, such as "cagt_01HX...".

      - `AdminAPIKeyActor object`

        - `type: optional "admin_api_key_actor"`

          default: admin_api_key_actor

        - `admin_api_key_id: string`

        - `ip_address: string`

        - `user_agent: string`

      - `ServiceAccountActor object`

        - `type: optional "service_account_actor"`

          default: service_account_actor

        - `ip_address: string`

        - `service_account_id: string`

        - `user_agent: string`

      - `ScimDirectorySyncActor object`

        - `type: optional "scim_directory_sync_actor"`

          default: scim_directory_sync_actor

        - `directory_id: string`

        - `workos_event_id: string`

        - `idp_connection_type: optional string or null`

      - `FederatedIdentityActor object`

        A federated external workload authenticated via a verified OIDC token.

        Carries the verified issuer, subject, and audience claims from the
        presented JWT.

        - `type: optional "federated_identity_actor"`

          default: federated_identity_actor

        - `issuer: string`

        - `subject: string`

        - `audience: optional array of string`

        - `ip_address: optional string or null`

        - `user_agent: optional string or null`

      - `FederatedActor object`

        An external identity asserted by a trusted provider — a cloud-provider
        gateway or a customer-registered federation issuer — acting without an
        Anthropic-provisioned account or service account.

        - `type: optional "federated_actor"`

          default: federated_actor

        - `provider: Aws or Azure or Gcp or Oidc`

          - `Aws object`

            Asserting party: the AWS account the organization is bound to.

            - `type: optional "aws"`

              default: aws

            - `account_id: string`

            - `signed_principal: string`

              The AWS-signed ARN of the IAM principal that requested the token.

          - `Azure object`

            Asserting party: the Azure subscription the organization is bound to.

            - `type: optional "azure"`

              default: azure

            - `subscription_id: string`

          - `Gcp object`

            Asserting party: the GCP project the organization is bound to.

            - `type: optional "gcp"`

              default: gcp

            - `project_number: string`

          - `Oidc object`

            Asserting party: a customer-registered OIDC federation issuer.

            - `type: optional "oidc"`

              default: oidc

            - `issuer: optional string or null`

              The federation issuer's URL. Null when the presented credential failed verification.

        - `ip_address: optional string or null`

        - `subject: optional string or null`

          The provider's verified identifier for the caller; its form depends on the provider.

        - `user_agent: optional string or null`

      - `AttestedDeviceActor object`

        An attested mobile device authenticated via Apple App Attest.

        - `type: optional "attested_device_actor"`

          default: attested_device_actor

        - `external_client_id: string`

        - `kid_hash: string`

        - `ip_address: optional string or null`

        - `user_agent: optional string or null`

    - `external_storage_id: string`

      Tagged ID of the deleted External Storage

    - `id: optional string`

      Unique identifier for the activity e.g. 'activity_abcd1234'

    - `created_at: optional string`

      When this activity occurred.

      format: date-time

    - `organization_id: optional string or null`

      Organization ID this activity is associated with

    - `organization_uuid: optional string or null`

      Organization UUID where the activity occurred. Null when the activity is not tied to an organization (for example, login and logout events or calls to the Compliance API).

  - `OrgExternalStorageDraining object`

    External Storage began draining: the workspace update or archive that detached it left no workspace using it. Once that detach takes effect, no new data goes to the storage's bucket; the data already in the bucket is kept until it expires.

    - `type: optional "org_external_storage_draining"`

      default: org_external_storage_draining

    - `actor: APIActor or UserActor or UnauthenticatedUserActor or 9 more`

      - `APIActor object`

        - `type: optional "api_actor"`

          default: api_actor

        - `api_key_id: string`

        - `ip_address: string`

        - `user_agent: string`

      - `UserActor object`

        - `type: optional "user_actor"`

          default: user_actor

        - `email_address: string`

          format: email

        - `ip_address: string`

        - `user_agent: string`

        - `user_id: string`

      - `UnauthenticatedUserActor object`

        - `type: optional "unauthenticated_user_actor"`

          default: unauthenticated_user_actor

        - `ip_address: string`

        - `user_agent: string`

        - `unauthenticated_email_address: optional string or null`

          format: email

      - `AnthropicActor object`

        - `type: optional "anthropic_actor"`

          default: anthropic_actor

        - `email_address: optional string or null`

          format: email

      - `SystemActor object`

        Automated background processing performed by Anthropic systems, acting
        without a user or customer credential.

        - `type: optional "system_actor"`

          default: system_actor

        - `service: optional string or null`

          Name of the automated process that performed the action, when known.

      - `AgentActor object`

        An agent acting under its own identity rather than a user's.

        - `type: optional "agent_actor"`

          default: agent_actor

        - `agent_id: string`

          The agent's ID, such as "cagt_01HX...".

      - `AdminAPIKeyActor object`

        - `type: optional "admin_api_key_actor"`

          default: admin_api_key_actor

        - `admin_api_key_id: string`

        - `ip_address: string`

        - `user_agent: string`

      - `ServiceAccountActor object`

        - `type: optional "service_account_actor"`

          default: service_account_actor

        - `ip_address: string`

        - `service_account_id: string`

        - `user_agent: string`

      - `ScimDirectorySyncActor object`

        - `type: optional "scim_directory_sync_actor"`

          default: scim_directory_sync_actor

        - `directory_id: string`

        - `workos_event_id: string`

        - `idp_connection_type: optional string or null`

      - `FederatedIdentityActor object`

        A federated external workload authenticated via a verified OIDC token.

        Carries the verified issuer, subject, and audience claims from the
        presented JWT.

        - `type: optional "federated_identity_actor"`

          default: federated_identity_actor

        - `issuer: string`

        - `subject: string`

        - `audience: optional array of string`

        - `ip_address: optional string or null`

        - `user_agent: optional string or null`

      - `FederatedActor object`

        An external identity asserted by a trusted provider — a cloud-provider
        gateway or a customer-registered federation issuer — acting without an
        Anthropic-provisioned account or service account.

        - `type: optional "federated_actor"`

          default: federated_actor

        - `provider: Aws or Azure or Gcp or Oidc`

          - `Aws object`

            Asserting party: the AWS account the organization is bound to.

            - `type: optional "aws"`

              default: aws

            - `account_id: string`

            - `signed_principal: string`

              The AWS-signed ARN of the IAM principal that requested the token.

          - `Azure object`

            Asserting party: the Azure subscription the organization is bound to.

            - `type: optional "azure"`

              default: azure

            - `subscription_id: string`

          - `Gcp object`

            Asserting party: the GCP project the organization is bound to.

            - `type: optional "gcp"`

              default: gcp

            - `project_number: string`

          - `Oidc object`

            Asserting party: a customer-registered OIDC federation issuer.

            - `type: optional "oidc"`

              default: oidc

            - `issuer: optional string or null`

              The federation issuer's URL. Null when the presented credential failed verification.

        - `ip_address: optional string or null`

        - `subject: optional string or null`

          The provider's verified identifier for the caller; its form depends on the provider.

        - `user_agent: optional string or null`

      - `AttestedDeviceActor object`

        An attested mobile device authenticated via Apple App Attest.

        - `type: optional "attested_device_actor"`

          default: attested_device_actor

        - `external_client_id: string`

        - `kid_hash: string`

        - `ip_address: optional string or null`

        - `user_agent: optional string or null`

    - `external_storage_id: string`

      Tagged ID of the draining External Storage

    - `id: optional string`

      Unique identifier for the activity e.g. 'activity_abcd1234'

    - `created_at: optional string`

      When this activity occurred.

      format: date-time

    - `organization_id: optional string or null`

      Organization ID this activity is associated with

    - `organization_uuid: optional string or null`

      Organization UUID where the activity occurred. Null when the activity is not tied to an organization (for example, login and logout events or calls to the Compliance API).

  - `OrgExternalStorageUpdated object`

    An organization updated its External Storage.

    - `type: optional "org_external_storage_updated"`

      default: org_external_storage_updated

    - `actor: APIActor or UserActor or UnauthenticatedUserActor or 9 more`

      - `APIActor object`

        - `type: optional "api_actor"`

          default: api_actor

        - `api_key_id: string`

        - `ip_address: string`

        - `user_agent: string`

      - `UserActor object`

        - `type: optional "user_actor"`

          default: user_actor

        - `email_address: string`

          format: email

        - `ip_address: string`

        - `user_agent: string`

        - `user_id: string`

      - `UnauthenticatedUserActor object`

        - `type: optional "unauthenticated_user_actor"`

          default: unauthenticated_user_actor

        - `ip_address: string`

        - `user_agent: string`

        - `unauthenticated_email_address: optional string or null`

          format: email

      - `AnthropicActor object`

        - `type: optional "anthropic_actor"`

          default: anthropic_actor

        - `email_address: optional string or null`

          format: email

      - `SystemActor object`

        Automated background processing performed by Anthropic systems, acting
        without a user or customer credential.

        - `type: optional "system_actor"`

          default: system_actor

        - `service: optional string or null`

          Name of the automated process that performed the action, when known.

      - `AgentActor object`

        An agent acting under its own identity rather than a user's.

        - `type: optional "agent_actor"`

          default: agent_actor

        - `agent_id: string`

          The agent's ID, such as "cagt_01HX...".

      - `AdminAPIKeyActor object`

        - `type: optional "admin_api_key_actor"`

          default: admin_api_key_actor

        - `admin_api_key_id: string`

        - `ip_address: string`

        - `user_agent: string`

      - `ServiceAccountActor object`

        - `type: optional "service_account_actor"`

          default: service_account_actor

        - `ip_address: string`

        - `service_account_id: string`

        - `user_agent: string`

      - `ScimDirectorySyncActor object`

        - `type: optional "scim_directory_sync_actor"`

          default: scim_directory_sync_actor

        - `directory_id: string`

        - `workos_event_id: string`

        - `idp_connection_type: optional string or null`

      - `FederatedIdentityActor object`

        A federated external workload authenticated via a verified OIDC token.

        Carries the verified issuer, subject, and audience claims from the
        presented JWT.

        - `type: optional "federated_identity_actor"`

          default: federated_identity_actor

        - `issuer: string`

        - `subject: string`

        - `audience: optional array of string`

        - `ip_address: optional string or null`

        - `user_agent: optional string or null`

      - `FederatedActor object`

        An external identity asserted by a trusted provider — a cloud-provider
        gateway or a customer-registered federation issuer — acting without an
        Anthropic-provisioned account or service account.

        - `type: optional "federated_actor"`

          default: federated_actor

        - `provider: Aws or Azure or Gcp or Oidc`

          - `Aws object`

            Asserting party: the AWS account the organization is bound to.

            - `type: optional "aws"`

              default: aws

            - `account_id: string`

            - `signed_principal: string`

              The AWS-signed ARN of the IAM principal that requested the token.

          - `Azure object`

            Asserting party: the Azure subscription the organization is bound to.

            - `type: optional "azure"`

              default: azure

            - `subscription_id: string`

          - `Gcp object`

            Asserting party: the GCP project the organization is bound to.

            - `type: optional "gcp"`

              default: gcp

            - `project_number: string`

          - `Oidc object`

            Asserting party: a customer-registered OIDC federation issuer.

            - `type: optional "oidc"`

              default: oidc

            - `issuer: optional string or null`

              The federation issuer's URL. Null when the presented credential failed verification.

        - `ip_address: optional string or null`

        - `subject: optional string or null`

          The provider's verified identifier for the caller; its form depends on the provider.

        - `user_agent: optional string or null`

      - `AttestedDeviceActor object`

        An attested mobile device authenticated via Apple App Attest.

        - `type: optional "attested_device_actor"`

          default: attested_device_actor

        - `external_client_id: string`

        - `kid_hash: string`

        - `ip_address: optional string or null`

        - `user_agent: optional string or null`

    - `external_storage_id: string`

      Tagged ID of the updated External Storage

    - `id: optional string`

      Unique identifier for the activity e.g. 'activity_abcd1234'

    - `created_at: optional string`

      When this activity occurred.

      format: date-time

    - `organization_id: optional string or null`

      Organization ID this activity is associated with

    - `organization_uuid: optional string or null`

      Organization UUID where the activity occurred. Null when the activity is not tied to an organization (for example, login and logout events or calls to the Compliance API).

    - `updates: optional array of object`

      The fields this update set, including any set to the value they already had

      - `type: "display_name" or "unspecified"`

        The External Storage field the update set

        - `"display_name"`

        - `"unspecified"`

      - `current_value: optional string or null`

        Field value after the update; absent when the field has no value

      - `previous_value: optional string or null`

        Field value before the update; absent when the field had no value

  - `OrgHipaaArtifactsTermsAccepted object`

    An owner of the organization accepted the terms for using artifacts with the HIPAA configuration enabled.

    - `type: optional "org_hipaa_artifacts_terms_accepted"`

      default: org_hipaa_artifacts_terms_accepted

    - `actor: APIActor or UserActor or UnauthenticatedUserActor or 9 more`

      - `APIActor object`

        - `type: optional "api_actor"`

          default: api_actor

        - `api_key_id: string`

        - `ip_address: string`

        - `user_agent: string`

      - `UserActor object`

        - `type: optional "user_actor"`

          default: user_actor

        - `email_address: string`

          format: email

        - `ip_address: string`

        - `user_agent: string`

        - `user_id: string`

      - `UnauthenticatedUserActor object`

        - `type: optional "unauthenticated_user_actor"`

          default: unauthenticated_user_actor

        - `ip_address: string`

        - `user_agent: string`

        - `unauthenticated_email_address: optional string or null`

          format: email

      - `AnthropicActor object`

        - `type: optional "anthropic_actor"`

          default: anthropic_actor

        - `email_address: optional string or null`

          format: email

      - `SystemActor object`

        Automated background processing performed by Anthropic systems, acting
        without a user or customer credential.

        - `type: optional "system_actor"`

          default: system_actor

        - `service: optional string or null`

          Name of the automated process that performed the action, when known.

      - `AgentActor object`

        An agent acting under its own identity rather than a user's.

        - `type: optional "agent_actor"`

          default: agent_actor

        - `agent_id: string`

          The agent's ID, such as "cagt_01HX...".

      - `AdminAPIKeyActor object`

        - `type: optional "admin_api_key_actor"`

          default: admin_api_key_actor

        - `admin_api_key_id: string`

        - `ip_address: string`

        - `user_agent: string`

      - `ServiceAccountActor object`

        - `type: optional "service_account_actor"`

          default: service_account_actor

        - `ip_address: string`

        - `service_account_id: string`

        - `user_agent: string`

      - `ScimDirectorySyncActor object`

        - `type: optional "scim_directory_sync_actor"`

          default: scim_directory_sync_actor

        - `directory_id: string`

        - `workos_event_id: string`

        - `idp_connection_type: optional string or null`

      - `FederatedIdentityActor object`

        A federated external workload authenticated via a verified OIDC token.

        Carries the verified issuer, subject, and audience claims from the
        presented JWT.

        - `type: optional "federated_identity_actor"`

          default: federated_identity_actor

        - `issuer: string`

        - `subject: string`

        - `audience: optional array of string`

        - `ip_address: optional string or null`

        - `user_agent: optional string or null`

      - `FederatedActor object`

        An external identity asserted by a trusted provider — a cloud-provider
        gateway or a customer-registered federation issuer — acting without an
        Anthropic-provisioned account or service account.

        - `type: optional "federated_actor"`

          default: federated_actor

        - `provider: Aws or Azure or Gcp or Oidc`

          - `Aws object`

            Asserting party: the AWS account the organization is bound to.

            - `type: optional "aws"`

              default: aws

            - `account_id: string`

            - `signed_principal: string`

              The AWS-signed ARN of the IAM principal that requested the token.

          - `Azure object`

            Asserting party: the Azure subscription the organization is bound to.

            - `type: optional "azure"`

              default: azure

            - `subscription_id: string`

          - `Gcp object`

            Asserting party: the GCP project the organization is bound to.

            - `type: optional "gcp"`

              default: gcp

            - `project_number: string`

          - `Oidc object`

            Asserting party: a customer-registered OIDC federation issuer.

            - `type: optional "oidc"`

              default: oidc

            - `issuer: optional string or null`

              The federation issuer's URL. Null when the presented credential failed verification.

        - `ip_address: optional string or null`

        - `subject: optional string or null`

          The provider's verified identifier for the caller; its form depends on the provider.

        - `user_agent: optional string or null`

      - `AttestedDeviceActor object`

        An attested mobile device authenticated via Apple App Attest.

        - `type: optional "attested_device_actor"`

          default: attested_device_actor

        - `external_client_id: string`

        - `kid_hash: string`

        - `ip_address: optional string or null`

        - `user_agent: optional string or null`

    - `terms_content_hash: string`

      SHA-256 digest (hex) of the terms that were accepted.

    - `terms_version_label: string`

      Version label of the terms that were accepted, e.g. "2026-10-02".

    - `id: optional string`

      Unique identifier for the activity e.g. 'activity_abcd1234'

    - `created_at: optional string`

      When this activity occurred.

      format: date-time

    - `organization_id: optional string or null`

      Organization ID this activity is associated with

    - `organization_uuid: optional string or null`

      Organization UUID where the activity occurred. Null when the activity is not tied to an organization (for example, login and logout events or calls to the Compliance API).

  - `OrgHipaaClaudeCodeCoworkRestrictionsDeferred object`

    The HIPAA configuration for Claude Code (local mode) and Cowork (local mode) was left off for the organization when the configuration launched, and stays off until it is applied.

    - `type: optional "org_hipaa_claude_code_cowork_restrictions_deferred"`

      default: org_hipaa_claude_code_cowork_restrictions_deferred

    - `actor: APIActor or UserActor or UnauthenticatedUserActor or 9 more`

      - `APIActor object`

        - `type: optional "api_actor"`

          default: api_actor

        - `api_key_id: string`

        - `ip_address: string`

        - `user_agent: string`

      - `UserActor object`

        - `type: optional "user_actor"`

          default: user_actor

        - `email_address: string`

          format: email

        - `ip_address: string`

        - `user_agent: string`

        - `user_id: string`

      - `UnauthenticatedUserActor object`

        - `type: optional "unauthenticated_user_actor"`

          default: unauthenticated_user_actor

        - `ip_address: string`

        - `user_agent: string`

        - `unauthenticated_email_address: optional string or null`

          format: email

      - `AnthropicActor object`

        - `type: optional "anthropic_actor"`

          default: anthropic_actor

        - `email_address: optional string or null`

          format: email

      - `SystemActor object`

        Automated background processing performed by Anthropic systems, acting
        without a user or customer credential.

        - `type: optional "system_actor"`

          default: system_actor

        - `service: optional string or null`

          Name of the automated process that performed the action, when known.

      - `AgentActor object`

        An agent acting under its own identity rather than a user's.

        - `type: optional "agent_actor"`

          default: agent_actor

        - `agent_id: string`

          The agent's ID, such as "cagt_01HX...".

      - `AdminAPIKeyActor object`

        - `type: optional "admin_api_key_actor"`

          default: admin_api_key_actor

        - `admin_api_key_id: string`

        - `ip_address: string`

        - `user_agent: string`

      - `ServiceAccountActor object`

        - `type: optional "service_account_actor"`

          default: service_account_actor

        - `ip_address: string`

        - `service_account_id: string`

        - `user_agent: string`

      - `ScimDirectorySyncActor object`

        - `type: optional "scim_directory_sync_actor"`

          default: scim_directory_sync_actor

        - `directory_id: string`

        - `workos_event_id: string`

        - `idp_connection_type: optional string or null`

      - `FederatedIdentityActor object`

        A federated external workload authenticated via a verified OIDC token.

        Carries the verified issuer, subject, and audience claims from the
        presented JWT.

        - `type: optional "federated_identity_actor"`

          default: federated_identity_actor

        - `issuer: string`

        - `subject: string`

        - `audience: optional array of string`

        - `ip_address: optional string or null`

        - `user_agent: optional string or null`

      - `FederatedActor object`

        An external identity asserted by a trusted provider — a cloud-provider
        gateway or a customer-registered federation issuer — acting without an
        Anthropic-provisioned account or service account.

        - `type: optional "federated_actor"`

          default: federated_actor

        - `provider: Aws or Azure or Gcp or Oidc`

          - `Aws object`

            Asserting party: the AWS account the organization is bound to.

            - `type: optional "aws"`

              default: aws

            - `account_id: string`

            - `signed_principal: string`

              The AWS-signed ARN of the IAM principal that requested the token.

          - `Azure object`

            Asserting party: the Azure subscription the organization is bound to.

            - `type: optional "azure"`

              default: azure

            - `subscription_id: string`

          - `Gcp object`

            Asserting party: the GCP project the organization is bound to.

            - `type: optional "gcp"`

              default: gcp

            - `project_number: string`

          - `Oidc object`

            Asserting party: a customer-registered OIDC federation issuer.

            - `type: optional "oidc"`

              default: oidc

            - `issuer: optional string or null`

              The federation issuer's URL. Null when the presented credential failed verification.

        - `ip_address: optional string or null`

        - `subject: optional string or null`

          The provider's verified identifier for the caller; its form depends on the provider.

        - `user_agent: optional string or null`

      - `AttestedDeviceActor object`

        An attested mobile device authenticated via Apple App Attest.

        - `type: optional "attested_device_actor"`

          default: attested_device_actor

        - `external_client_id: string`

        - `kid_hash: string`

        - `ip_address: optional string or null`

        - `user_agent: optional string or null`

    - `id: optional string`

      Unique identifier for the activity e.g. 'activity_abcd1234'

    - `created_at: optional string`

      When this activity occurred.

      format: date-time

    - `organization_id: optional string or null`

      Organization ID this activity is associated with

    - `organization_uuid: optional string or null`

      Organization UUID where the activity occurred. Null when the activity is not tied to an organization (for example, login and logout events or calls to the Compliance API).

  - `OrgHipaaClaudeCodeCoworkRestrictionsEnabled object`

    The HIPAA configuration was applied to Claude Code (local mode) and Cowork (local mode) for the organization.

    - `type: optional "org_hipaa_claude_code_cowork_restrictions_enabled"`

      default: org_hipaa_claude_code_cowork_restrictions_enabled

    - `actor: APIActor or UserActor or UnauthenticatedUserActor or 9 more`

      - `APIActor object`

        - `type: optional "api_actor"`

          default: api_actor

        - `api_key_id: string`

        - `ip_address: string`

        - `user_agent: string`

      - `UserActor object`

        - `type: optional "user_actor"`

          default: user_actor

        - `email_address: string`

          format: email

        - `ip_address: string`

        - `user_agent: string`

        - `user_id: string`

      - `UnauthenticatedUserActor object`

        - `type: optional "unauthenticated_user_actor"`

          default: unauthenticated_user_actor

        - `ip_address: string`

        - `user_agent: string`

        - `unauthenticated_email_address: optional string or null`

          format: email

      - `AnthropicActor object`

        - `type: optional "anthropic_actor"`

          default: anthropic_actor

        - `email_address: optional string or null`

          format: email

      - `SystemActor object`

        Automated background processing performed by Anthropic systems, acting
        without a user or customer credential.

        - `type: optional "system_actor"`

          default: system_actor

        - `service: optional string or null`

          Name of the automated process that performed the action, when known.

      - `AgentActor object`

        An agent acting under its own identity rather than a user's.

        - `type: optional "agent_actor"`

          default: agent_actor

        - `agent_id: string`

          The agent's ID, such as "cagt_01HX...".

      - `AdminAPIKeyActor object`

        - `type: optional "admin_api_key_actor"`

          default: admin_api_key_actor

        - `admin_api_key_id: string`

        - `ip_address: string`

        - `user_agent: string`

      - `ServiceAccountActor object`

        - `type: optional "service_account_actor"`

          default: service_account_actor

        - `ip_address: string`

        - `service_account_id: string`

        - `user_agent: string`

      - `ScimDirectorySyncActor object`

        - `type: optional "scim_directory_sync_actor"`

          default: scim_directory_sync_actor

        - `directory_id: string`

        - `workos_event_id: string`

        - `idp_connection_type: optional string or null`

      - `FederatedIdentityActor object`

        A federated external workload authenticated via a verified OIDC token.

        Carries the verified issuer, subject, and audience claims from the
        presented JWT.

        - `type: optional "federated_identity_actor"`

          default: federated_identity_actor

        - `issuer: string`

        - `subject: string`

        - `audience: optional array of string`

        - `ip_address: optional string or null`

        - `user_agent: optional string or null`

      - `FederatedActor object`

        An external identity asserted by a trusted provider — a cloud-provider
        gateway or a customer-registered federation issuer — acting without an
        Anthropic-provisioned account or service account.

        - `type: optional "federated_actor"`

          default: federated_actor

        - `provider: Aws or Azure or Gcp or Oidc`

          - `Aws object`

            Asserting party: the AWS account the organization is bound to.

            - `type: optional "aws"`

              default: aws

            - `account_id: string`

            - `signed_principal: string`

              The AWS-signed ARN of the IAM principal that requested the token.

          - `Azure object`

            Asserting party: the Azure subscription the organization is bound to.

            - `type: optional "azure"`

              default: azure

            - `subscription_id: string`

          - `Gcp object`

            Asserting party: the GCP project the organization is bound to.

            - `type: optional "gcp"`

              default: gcp

            - `project_number: string`

          - `Oidc object`

            Asserting party: a customer-registered OIDC federation issuer.

            - `type: optional "oidc"`

              default: oidc

            - `issuer: optional string or null`

              The federation issuer's URL. Null when the presented credential failed verification.

        - `ip_address: optional string or null`

        - `subject: optional string or null`

          The provider's verified identifier for the caller; its form depends on the provider.

        - `user_agent: optional string or null`

      - `AttestedDeviceActor object`

        An attested mobile device authenticated via Apple App Attest.

        - `type: optional "attested_device_actor"`

          default: attested_device_actor

        - `external_client_id: string`

        - `kid_hash: string`

        - `ip_address: optional string or null`

        - `user_agent: optional string or null`

    - `reason: "admin_opt_in" or "enabled_by_anthropic" or "unspecified"`

      Why the HIPAA configuration was applied: "admin_opt_in" when an administrator of the organization applied it, "enabled_by_anthropic" when Anthropic applied it for the organization.

      - `"admin_opt_in"`

      - `"enabled_by_anthropic"`

      - `"unspecified"`

    - `id: optional string`

      Unique identifier for the activity e.g. 'activity_abcd1234'

    - `created_at: optional string`

      When this activity occurred.

      format: date-time

    - `organization_id: optional string or null`

      Organization ID this activity is associated with

    - `organization_uuid: optional string or null`

      Organization UUID where the activity occurred. Null when the activity is not tied to an organization (for example, login and logout events or calls to the Compliance API).

  - `OrgHipaaFullConfigurationEnabled object`

    The unified HIPAA configuration, which extends the HIPAA configuration to unified Claude, Claude Code cloud sessions and other cloud features, was enabled for the organization.

    - `type: optional "org_hipaa_full_configuration_enabled"`

      default: org_hipaa_full_configuration_enabled

    - `actor: APIActor or UserActor or UnauthenticatedUserActor or 9 more`

      - `APIActor object`

        - `type: optional "api_actor"`

          default: api_actor

        - `api_key_id: string`

        - `ip_address: string`

        - `user_agent: string`

      - `UserActor object`

        - `type: optional "user_actor"`

          default: user_actor

        - `email_address: string`

          format: email

        - `ip_address: string`

        - `user_agent: string`

        - `user_id: string`

      - `UnauthenticatedUserActor object`

        - `type: optional "unauthenticated_user_actor"`

          default: unauthenticated_user_actor

        - `ip_address: string`

        - `user_agent: string`

        - `unauthenticated_email_address: optional string or null`

          format: email

      - `AnthropicActor object`

        - `type: optional "anthropic_actor"`

          default: anthropic_actor

        - `email_address: optional string or null`

          format: email

      - `SystemActor object`

        Automated background processing performed by Anthropic systems, acting
        without a user or customer credential.

        - `type: optional "system_actor"`

          default: system_actor

        - `service: optional string or null`

          Name of the automated process that performed the action, when known.

      - `AgentActor object`

        An agent acting under its own identity rather than a user's.

        - `type: optional "agent_actor"`

          default: agent_actor

        - `agent_id: string`

          The agent's ID, such as "cagt_01HX...".

      - `AdminAPIKeyActor object`

        - `type: optional "admin_api_key_actor"`

          default: admin_api_key_actor

        - `admin_api_key_id: string`

        - `ip_address: string`

        - `user_agent: string`

      - `ServiceAccountActor object`

        - `type: optional "service_account_actor"`

          default: service_account_actor

        - `ip_address: string`

        - `service_account_id: string`

        - `user_agent: string`

      - `ScimDirectorySyncActor object`

        - `type: optional "scim_directory_sync_actor"`

          default: scim_directory_sync_actor

        - `directory_id: string`

        - `workos_event_id: string`

        - `idp_connection_type: optional string or null`

      - `FederatedIdentityActor object`

        A federated external workload authenticated via a verified OIDC token.

        Carries the verified issuer, subject, and audience claims from the
        presented JWT.

        - `type: optional "federated_identity_actor"`

          default: federated_identity_actor

        - `issuer: string`

        - `subject: string`

        - `audience: optional array of string`

        - `ip_address: optional string or null`

        - `user_agent: optional string or null`

      - `FederatedActor object`

        An external identity asserted by a trusted provider — a cloud-provider
        gateway or a customer-registered federation issuer — acting without an
        Anthropic-provisioned account or service account.

        - `type: optional "federated_actor"`

          default: federated_actor

        - `provider: Aws or Azure or Gcp or Oidc`

          - `Aws object`

            Asserting party: the AWS account the organization is bound to.

            - `type: optional "aws"`

              default: aws

            - `account_id: string`

            - `signed_principal: string`

              The AWS-signed ARN of the IAM principal that requested the token.

          - `Azure object`

            Asserting party: the Azure subscription the organization is bound to.

            - `type: optional "azure"`

              default: azure

            - `subscription_id: string`

          - `Gcp object`

            Asserting party: the GCP project the organization is bound to.

            - `type: optional "gcp"`

              default: gcp

            - `project_number: string`

          - `Oidc object`

            Asserting party: a customer-registered OIDC federation issuer.

            - `type: optional "oidc"`

              default: oidc

            - `issuer: optional string or null`

              The federation issuer's URL. Null when the presented credential failed verification.

        - `ip_address: optional string or null`

        - `subject: optional string or null`

          The provider's verified identifier for the caller; its form depends on the provider.

        - `user_agent: optional string or null`

      - `AttestedDeviceActor object`

        An attested mobile device authenticated via Apple App Attest.

        - `type: optional "attested_device_actor"`

          default: attested_device_actor

        - `external_client_id: string`

        - `kid_hash: string`

        - `ip_address: optional string or null`

        - `user_agent: optional string or null`

    - `reason: "admin_opt_in" or "enabled_by_anthropic" or "unspecified"`

      Why the unified HIPAA configuration was enabled: "admin_opt_in" when an administrator of the organization enabled it, "enabled_by_anthropic" when Anthropic enabled it for the organization.

      - `"admin_opt_in"`

      - `"enabled_by_anthropic"`

      - `"unspecified"`

    - `id: optional string`

      Unique identifier for the activity e.g. 'activity_abcd1234'

    - `acknowledgement_version_label: optional string or null`

      Version label of the acknowledgement text that the administrator was shown and agreed to when enabling the unified HIPAA configuration; absent when Anthropic enabled the configuration.

    - `baa_content_hash: optional string or null`

      SHA-256 digest (hex) of the Business Associate Agreement that the administrator accepted when enabling the unified HIPAA configuration; absent when no agreement was accepted at that step, for example because Anthropic enabled the configuration.

    - `baa_version_label: optional string or null`

      Version label of the Business Associate Agreement that the administrator accepted when enabling the unified HIPAA configuration, e.g. "2026-05-06"; absent when no agreement was accepted at that step, for example because Anthropic enabled the configuration.

    - `created_at: optional string`

      When this activity occurred.

      format: date-time

    - `organization_id: optional string or null`

      Organization ID this activity is associated with

    - `organization_uuid: optional string or null`

      Organization UUID where the activity occurred. Null when the activity is not tied to an organization (for example, login and logout events or calls to the Compliance API).

  - `OrgHipaaSelfServeEnabled object`

    A primary owner accepted the Business Associate Agreement and enabled the HIPAA configuration for the organization through the self-serve flow.

    - `type: optional "org_hipaa_self_serve_enabled"`

      default: org_hipaa_self_serve_enabled

    - `actor: APIActor or UserActor or UnauthenticatedUserActor or 9 more`

      - `APIActor object`

        - `type: optional "api_actor"`

          default: api_actor

        - `api_key_id: string`

        - `ip_address: string`

        - `user_agent: string`

      - `UserActor object`

        - `type: optional "user_actor"`

          default: user_actor

        - `email_address: string`

          format: email

        - `ip_address: string`

        - `user_agent: string`

        - `user_id: string`

      - `UnauthenticatedUserActor object`

        - `type: optional "unauthenticated_user_actor"`

          default: unauthenticated_user_actor

        - `ip_address: string`

        - `user_agent: string`

        - `unauthenticated_email_address: optional string or null`

          format: email

      - `AnthropicActor object`

        - `type: optional "anthropic_actor"`

          default: anthropic_actor

        - `email_address: optional string or null`

          format: email

      - `SystemActor object`

        Automated background processing performed by Anthropic systems, acting
        without a user or customer credential.

        - `type: optional "system_actor"`

          default: system_actor

        - `service: optional string or null`

          Name of the automated process that performed the action, when known.

      - `AgentActor object`

        An agent acting under its own identity rather than a user's.

        - `type: optional "agent_actor"`

          default: agent_actor

        - `agent_id: string`

          The agent's ID, such as "cagt_01HX...".

      - `AdminAPIKeyActor object`

        - `type: optional "admin_api_key_actor"`

          default: admin_api_key_actor

        - `admin_api_key_id: string`

        - `ip_address: string`

        - `user_agent: string`

      - `ServiceAccountActor object`

        - `type: optional "service_account_actor"`

          default: service_account_actor

        - `ip_address: string`

        - `service_account_id: string`

        - `user_agent: string`

      - `ScimDirectorySyncActor object`

        - `type: optional "scim_directory_sync_actor"`

          default: scim_directory_sync_actor

        - `directory_id: string`

        - `workos_event_id: string`

        - `idp_connection_type: optional string or null`

      - `FederatedIdentityActor object`

        A federated external workload authenticated via a verified OIDC token.

        Carries the verified issuer, subject, and audience claims from the
        presented JWT.

        - `type: optional "federated_identity_actor"`

          default: federated_identity_actor

        - `issuer: string`

        - `subject: string`

        - `audience: optional array of string`

        - `ip_address: optional string or null`

        - `user_agent: optional string or null`

      - `FederatedActor object`

        An external identity asserted by a trusted provider — a cloud-provider
        gateway or a customer-registered federation issuer — acting without an
        Anthropic-provisioned account or service account.

        - `type: optional "federated_actor"`

          default: federated_actor

        - `provider: Aws or Azure or Gcp or Oidc`

          - `Aws object`

            Asserting party: the AWS account the organization is bound to.

            - `type: optional "aws"`

              default: aws

            - `account_id: string`

            - `signed_principal: string`

              The AWS-signed ARN of the IAM principal that requested the token.

          - `Azure object`

            Asserting party: the Azure subscription the organization is bound to.

            - `type: optional "azure"`

              default: azure

            - `subscription_id: string`

          - `Gcp object`

            Asserting party: the GCP project the organization is bound to.

            - `type: optional "gcp"`

              default: gcp

            - `project_number: string`

          - `Oidc object`

            Asserting party: a customer-registered OIDC federation issuer.

            - `type: optional "oidc"`

              default: oidc

            - `issuer: optional string or null`

              The federation issuer's URL. Null when the presented credential failed verification.

        - `ip_address: optional string or null`

        - `subject: optional string or null`

          The provider's verified identifier for the caller; its form depends on the provider.

        - `user_agent: optional string or null`

      - `AttestedDeviceActor object`

        An attested mobile device authenticated via Apple App Attest.

        - `type: optional "attested_device_actor"`

          default: attested_device_actor

        - `external_client_id: string`

        - `kid_hash: string`

        - `ip_address: optional string or null`

        - `user_agent: optional string or null`

    - `baa_content_hash: string`

      SHA-256 digest (hex) of the Business Associate Agreement that was accepted.

    - `baa_version_label: string`

      Version label of the Business Associate Agreement that was accepted, e.g. "2026-05-06".

    - `setup_guide_content_hash: string`

      SHA-256 digest (hex) of the HIPAA setup guide that was current when the HIPAA configuration was enabled.

    - `id: optional string`

      Unique identifier for the activity e.g. 'activity_abcd1234'

    - `created_at: optional string`

      When this activity occurred.

      format: date-time

    - `organization_id: optional string or null`

      Organization ID this activity is associated with

    - `organization_uuid: optional string or null`

      Organization UUID where the activity occurred. Null when the activity is not tied to an organization (for example, login and logout events or calls to the Compliance API).

  - `OrgIPRestrictionCreated object`

    Organization IP restriction was created.

    - `type: optional "org_ip_restriction_created"`

      default: org_ip_restriction_created

    - `actor: APIActor or UserActor or UnauthenticatedUserActor or 9 more`

      - `APIActor object`

        - `type: optional "api_actor"`

          default: api_actor

        - `api_key_id: string`

        - `ip_address: string`

        - `user_agent: string`

      - `UserActor object`

        - `type: optional "user_actor"`

          default: user_actor

        - `email_address: string`

          format: email

        - `ip_address: string`

        - `user_agent: string`

        - `user_id: string`

      - `UnauthenticatedUserActor object`

        - `type: optional "unauthenticated_user_actor"`

          default: unauthenticated_user_actor

        - `ip_address: string`

        - `user_agent: string`

        - `unauthenticated_email_address: optional string or null`

          format: email

      - `AnthropicActor object`

        - `type: optional "anthropic_actor"`

          default: anthropic_actor

        - `email_address: optional string or null`

          format: email

      - `SystemActor object`

        Automated background processing performed by Anthropic systems, acting
        without a user or customer credential.

        - `type: optional "system_actor"`

          default: system_actor

        - `service: optional string or null`

          Name of the automated process that performed the action, when known.

      - `AgentActor object`

        An agent acting under its own identity rather than a user's.

        - `type: optional "agent_actor"`

          default: agent_actor

        - `agent_id: string`

          The agent's ID, such as "cagt_01HX...".

      - `AdminAPIKeyActor object`

        - `type: optional "admin_api_key_actor"`

          default: admin_api_key_actor

        - `admin_api_key_id: string`

        - `ip_address: string`

        - `user_agent: string`

      - `ServiceAccountActor object`

        - `type: optional "service_account_actor"`

          default: service_account_actor

        - `ip_address: string`

        - `service_account_id: string`

        - `user_agent: string`

      - `ScimDirectorySyncActor object`

        - `type: optional "scim_directory_sync_actor"`

          default: scim_directory_sync_actor

        - `directory_id: string`

        - `workos_event_id: string`

        - `idp_connection_type: optional string or null`

      - `FederatedIdentityActor object`

        A federated external workload authenticated via a verified OIDC token.

        Carries the verified issuer, subject, and audience claims from the
        presented JWT.

        - `type: optional "federated_identity_actor"`

          default: federated_identity_actor

        - `issuer: string`

        - `subject: string`

        - `audience: optional array of string`

        - `ip_address: optional string or null`

        - `user_agent: optional string or null`

      - `FederatedActor object`

        An external identity asserted by a trusted provider — a cloud-provider
        gateway or a customer-registered federation issuer — acting without an
        Anthropic-provisioned account or service account.

        - `type: optional "federated_actor"`

          default: federated_actor

        - `provider: Aws or Azure or Gcp or Oidc`

          - `Aws object`

            Asserting party: the AWS account the organization is bound to.

            - `type: optional "aws"`

              default: aws

            - `account_id: string`

            - `signed_principal: string`

              The AWS-signed ARN of the IAM principal that requested the token.

          - `Azure object`

            Asserting party: the Azure subscription the organization is bound to.

            - `type: optional "azure"`

              default: azure

            - `subscription_id: string`

          - `Gcp object`

            Asserting party: the GCP project the organization is bound to.

            - `type: optional "gcp"`

              default: gcp

            - `project_number: string`

          - `Oidc object`

            Asserting party: a customer-registered OIDC federation issuer.

            - `type: optional "oidc"`

              default: oidc

            - `issuer: optional string or null`

              The federation issuer's URL. Null when the presented credential failed verification.

        - `ip_address: optional string or null`

        - `subject: optional string or null`

          The provider's verified identifier for the caller; its form depends on the provider.

        - `user_agent: optional string or null`

      - `AttestedDeviceActor object`

        An attested mobile device authenticated via Apple App Attest.

        - `type: optional "attested_device_actor"`

          default: attested_device_actor

        - `external_client_id: string`

        - `kid_hash: string`

        - `ip_address: optional string or null`

        - `user_agent: optional string or null`

    - `id: optional string`

      Unique identifier for the activity e.g. 'activity_abcd1234'

    - `created_at: optional string`

      When this activity occurred.

      format: date-time

    - `ip_range: optional string or null`

      The IP range added to the allowlist, e.g. "192.0.2.0/24", which is not enforced while it is inactive or the IP allowlist is turned off; absent for activities recorded before this field was added.

    - `ip_range_active: optional boolean or null`

      Whether the IP range is active on the allowlist (true) or saved but inactive (false) when it was added; absent for activities recorded before this field was added.

    - `organization_id: optional string or null`

      Organization ID this activity is associated with

    - `organization_uuid: optional string or null`

      Organization UUID where the activity occurred. Null when the activity is not tied to an organization (for example, login and logout events or calls to the Compliance API).

  - `OrgIPRestrictionDeleted object`

    Organization IP restriction was deleted.

    - `type: optional "org_ip_restriction_deleted"`

      default: org_ip_restriction_deleted

    - `actor: APIActor or UserActor or UnauthenticatedUserActor or 9 more`

      - `APIActor object`

        - `type: optional "api_actor"`

          default: api_actor

        - `api_key_id: string`

        - `ip_address: string`

        - `user_agent: string`

      - `UserActor object`

        - `type: optional "user_actor"`

          default: user_actor

        - `email_address: string`

          format: email

        - `ip_address: string`

        - `user_agent: string`

        - `user_id: string`

      - `UnauthenticatedUserActor object`

        - `type: optional "unauthenticated_user_actor"`

          default: unauthenticated_user_actor

        - `ip_address: string`

        - `user_agent: string`

        - `unauthenticated_email_address: optional string or null`

          format: email

      - `AnthropicActor object`

        - `type: optional "anthropic_actor"`

          default: anthropic_actor

        - `email_address: optional string or null`

          format: email

      - `SystemActor object`

        Automated background processing performed by Anthropic systems, acting
        without a user or customer credential.

        - `type: optional "system_actor"`

          default: system_actor

        - `service: optional string or null`

          Name of the automated process that performed the action, when known.

      - `AgentActor object`

        An agent acting under its own identity rather than a user's.

        - `type: optional "agent_actor"`

          default: agent_actor

        - `agent_id: string`

          The agent's ID, such as "cagt_01HX...".

      - `AdminAPIKeyActor object`

        - `type: optional "admin_api_key_actor"`

          default: admin_api_key_actor

        - `admin_api_key_id: string`

        - `ip_address: string`

        - `user_agent: string`

      - `ServiceAccountActor object`

        - `type: optional "service_account_actor"`

          default: service_account_actor

        - `ip_address: string`

        - `service_account_id: string`

        - `user_agent: string`

      - `ScimDirectorySyncActor object`

        - `type: optional "scim_directory_sync_actor"`

          default: scim_directory_sync_actor

        - `directory_id: string`

        - `workos_event_id: string`

        - `idp_connection_type: optional string or null`

      - `FederatedIdentityActor object`

        A federated external workload authenticated via a verified OIDC token.

        Carries the verified issuer, subject, and audience claims from the
        presented JWT.

        - `type: optional "federated_identity_actor"`

          default: federated_identity_actor

        - `issuer: string`

        - `subject: string`

        - `audience: optional array of string`

        - `ip_address: optional string or null`

        - `user_agent: optional string or null`

      - `FederatedActor object`

        An external identity asserted by a trusted provider — a cloud-provider
        gateway or a customer-registered federation issuer — acting without an
        Anthropic-provisioned account or service account.

        - `type: optional "federated_actor"`

          default: federated_actor

        - `provider: Aws or Azure or Gcp or Oidc`

          - `Aws object`

            Asserting party: the AWS account the organization is bound to.

            - `type: optional "aws"`

              default: aws

            - `account_id: string`

            - `signed_principal: string`

              The AWS-signed ARN of the IAM principal that requested the token.

          - `Azure object`

            Asserting party: the Azure subscription the organization is bound to.

            - `type: optional "azure"`

              default: azure

            - `subscription_id: string`

          - `Gcp object`

            Asserting party: the GCP project the organization is bound to.

            - `type: optional "gcp"`

              default: gcp

            - `project_number: string`

          - `Oidc object`

            Asserting party: a customer-registered OIDC federation issuer.

            - `type: optional "oidc"`

              default: oidc

            - `issuer: optional string or null`

              The federation issuer's URL. Null when the presented credential failed verification.

        - `ip_address: optional string or null`

        - `subject: optional string or null`

          The provider's verified identifier for the caller; its form depends on the provider.

        - `user_agent: optional string or null`

      - `AttestedDeviceActor object`

        An attested mobile device authenticated via Apple App Attest.

        - `type: optional "attested_device_actor"`

          default: attested_device_actor

        - `external_client_id: string`

        - `kid_hash: string`

        - `ip_address: optional string or null`

        - `user_agent: optional string or null`

    - `id: optional string`

      Unique identifier for the activity e.g. 'activity_abcd1234'

    - `created_at: optional string`

      When this activity occurred.

      format: date-time

    - `ip_range: optional string or null`

      The IP range removed from the allowlist, e.g. "192.0.2.0/24"; absent for activities recorded before this field was added.

    - `ip_range_active: optional boolean or null`

      Whether the IP range was active on the allowlist (true) or saved but inactive (false) before it was removed; absent for activities recorded before this field was added.

    - `organization_id: optional string or null`

      Organization ID this activity is associated with

    - `organization_uuid: optional string or null`

      Organization UUID where the activity occurred. Null when the activity is not tied to an organization (for example, login and logout events or calls to the Compliance API).

  - `OrgIPRestrictionUpdated object`

    Organization IP restriction was updated.

    - `type: optional "org_ip_restriction_updated"`

      default: org_ip_restriction_updated

    - `actor: APIActor or UserActor or UnauthenticatedUserActor or 9 more`

      - `APIActor object`

        - `type: optional "api_actor"`

          default: api_actor

        - `api_key_id: string`

        - `ip_address: string`

        - `user_agent: string`

      - `UserActor object`

        - `type: optional "user_actor"`

          default: user_actor

        - `email_address: string`

          format: email

        - `ip_address: string`

        - `user_agent: string`

        - `user_id: string`

      - `UnauthenticatedUserActor object`

        - `type: optional "unauthenticated_user_actor"`

          default: unauthenticated_user_actor

        - `ip_address: string`

        - `user_agent: string`

        - `unauthenticated_email_address: optional string or null`

          format: email

      - `AnthropicActor object`

        - `type: optional "anthropic_actor"`

          default: anthropic_actor

        - `email_address: optional string or null`

          format: email

      - `SystemActor object`

        Automated background processing performed by Anthropic systems, acting
        without a user or customer credential.

        - `type: optional "system_actor"`

          default: system_actor

        - `service: optional string or null`

          Name of the automated process that performed the action, when known.

      - `AgentActor object`

        An agent acting under its own identity rather than a user's.

        - `type: optional "agent_actor"`

          default: agent_actor

        - `agent_id: string`

          The agent's ID, such as "cagt_01HX...".

      - `AdminAPIKeyActor object`

        - `type: optional "admin_api_key_actor"`

          default: admin_api_key_actor

        - `admin_api_key_id: string`

        - `ip_address: string`

        - `user_agent: string`

      - `ServiceAccountActor object`

        - `type: optional "service_account_actor"`

          default: service_account_actor

        - `ip_address: string`

        - `service_account_id: string`

        - `user_agent: string`

      - `ScimDirectorySyncActor object`

        - `type: optional "scim_directory_sync_actor"`

          default: scim_directory_sync_actor

        - `directory_id: string`

        - `workos_event_id: string`

        - `idp_connection_type: optional string or null`

      - `FederatedIdentityActor object`

        A federated external workload authenticated via a verified OIDC token.

        Carries the verified issuer, subject, and audience claims from the
        presented JWT.

        - `type: optional "federated_identity_actor"`

          default: federated_identity_actor

        - `issuer: string`

        - `subject: string`

        - `audience: optional array of string`

        - `ip_address: optional string or null`

        - `user_agent: optional string or null`

      - `FederatedActor object`

        An external identity asserted by a trusted provider — a cloud-provider
        gateway or a customer-registered federation issuer — acting without an
        Anthropic-provisioned account or service account.

        - `type: optional "federated_actor"`

          default: federated_actor

        - `provider: Aws or Azure or Gcp or Oidc`

          - `Aws object`

            Asserting party: the AWS account the organization is bound to.

            - `type: optional "aws"`

              default: aws

            - `account_id: string`

            - `signed_principal: string`

              The AWS-signed ARN of the IAM principal that requested the token.

          - `Azure object`

            Asserting party: the Azure subscription the organization is bound to.

            - `type: optional "azure"`

              default: azure

            - `subscription_id: string`

          - `Gcp object`

            Asserting party: the GCP project the organization is bound to.

            - `type: optional "gcp"`

              default: gcp

            - `project_number: string`

          - `Oidc object`

            Asserting party: a customer-registered OIDC federation issuer.

            - `type: optional "oidc"`

              default: oidc

            - `issuer: optional string or null`

              The federation issuer's URL. Null when the presented credential failed verification.

        - `ip_address: optional string or null`

        - `subject: optional string or null`

          The provider's verified identifier for the caller; its form depends on the provider.

        - `user_agent: optional string or null`

      - `AttestedDeviceActor object`

        An attested mobile device authenticated via Apple App Attest.

        - `type: optional "attested_device_actor"`

          default: attested_device_actor

        - `external_client_id: string`

        - `kid_hash: string`

        - `ip_address: optional string or null`

        - `user_agent: optional string or null`

    - `id: optional string`

      Unique identifier for the activity e.g. 'activity_abcd1234'

    - `created_at: optional string`

      When this activity occurred.

      format: date-time

    - `ip_allowlist_console_enforced: optional boolean or null`

      Whether the organization's IP allowlist also applies to its IP allowlist settings page (true), or people who can change the allowlist may open that page from any address (false), after this change; absent when the change was not to this setting, and for activities recorded before this field was added.

    - `ip_allowlist_enabled: optional boolean or null`

      Whether the organization's IP allowlist is turned on (true) or off (false) after this change; absent when the change did not turn the IP allowlist on or off, and for activities recorded before this field was added.

    - `ip_range: optional string or null`

      The IP range this change applied to, as it is after the change, e.g. "192.0.2.0/24"; absent when the change was not to an individual IP range, and for activities recorded before this field was added.

    - `ip_range_active: optional boolean or null`

      Whether the IP range is active on the allowlist (true) or saved but inactive (false) after this change; absent when the change did not turn the range on or off.

    - `organization_id: optional string or null`

      Organization ID this activity is associated with

    - `organization_uuid: optional string or null`

      Organization UUID where the activity occurred. Null when the activity is not tied to an organization (for example, login and logout events or calls to the Compliance API).

    - `previous_ip_range: optional string or null`

      The IP range before this change; absent unless the range itself was changed.

  - `OrgIdpConnectionCreated object`

    An identity provider connection was added to the parent organization.

    - `type: optional "org_idp_connection_created"`

      default: org_idp_connection_created

    - `actor: APIActor or UserActor or UnauthenticatedUserActor or 9 more`

      - `APIActor object`

        - `type: optional "api_actor"`

          default: api_actor

        - `api_key_id: string`

        - `ip_address: string`

        - `user_agent: string`

      - `UserActor object`

        - `type: optional "user_actor"`

          default: user_actor

        - `email_address: string`

          format: email

        - `ip_address: string`

        - `user_agent: string`

        - `user_id: string`

      - `UnauthenticatedUserActor object`

        - `type: optional "unauthenticated_user_actor"`

          default: unauthenticated_user_actor

        - `ip_address: string`

        - `user_agent: string`

        - `unauthenticated_email_address: optional string or null`

          format: email

      - `AnthropicActor object`

        - `type: optional "anthropic_actor"`

          default: anthropic_actor

        - `email_address: optional string or null`

          format: email

      - `SystemActor object`

        Automated background processing performed by Anthropic systems, acting
        without a user or customer credential.

        - `type: optional "system_actor"`

          default: system_actor

        - `service: optional string or null`

          Name of the automated process that performed the action, when known.

      - `AgentActor object`

        An agent acting under its own identity rather than a user's.

        - `type: optional "agent_actor"`

          default: agent_actor

        - `agent_id: string`

          The agent's ID, such as "cagt_01HX...".

      - `AdminAPIKeyActor object`

        - `type: optional "admin_api_key_actor"`

          default: admin_api_key_actor

        - `admin_api_key_id: string`

        - `ip_address: string`

        - `user_agent: string`

      - `ServiceAccountActor object`

        - `type: optional "service_account_actor"`

          default: service_account_actor

        - `ip_address: string`

        - `service_account_id: string`

        - `user_agent: string`

      - `ScimDirectorySyncActor object`

        - `type: optional "scim_directory_sync_actor"`

          default: scim_directory_sync_actor

        - `directory_id: string`

        - `workos_event_id: string`

        - `idp_connection_type: optional string or null`

      - `FederatedIdentityActor object`

        A federated external workload authenticated via a verified OIDC token.

        Carries the verified issuer, subject, and audience claims from the
        presented JWT.

        - `type: optional "federated_identity_actor"`

          default: federated_identity_actor

        - `issuer: string`

        - `subject: string`

        - `audience: optional array of string`

        - `ip_address: optional string or null`

        - `user_agent: optional string or null`

      - `FederatedActor object`

        An external identity asserted by a trusted provider — a cloud-provider
        gateway or a customer-registered federation issuer — acting without an
        Anthropic-provisioned account or service account.

        - `type: optional "federated_actor"`

          default: federated_actor

        - `provider: Aws or Azure or Gcp or Oidc`

          - `Aws object`

            Asserting party: the AWS account the organization is bound to.

            - `type: optional "aws"`

              default: aws

            - `account_id: string`

            - `signed_principal: string`

              The AWS-signed ARN of the IAM principal that requested the token.

          - `Azure object`

            Asserting party: the Azure subscription the organization is bound to.

            - `type: optional "azure"`

              default: azure

            - `subscription_id: string`

          - `Gcp object`

            Asserting party: the GCP project the organization is bound to.

            - `type: optional "gcp"`

              default: gcp

            - `project_number: string`

          - `Oidc object`

            Asserting party: a customer-registered OIDC federation issuer.

            - `type: optional "oidc"`

              default: oidc

            - `issuer: optional string or null`

              The federation issuer's URL. Null when the presented credential failed verification.

        - `ip_address: optional string or null`

        - `subject: optional string or null`

          The provider's verified identifier for the caller; its form depends on the provider.

        - `user_agent: optional string or null`

      - `AttestedDeviceActor object`

        An attested mobile device authenticated via Apple App Attest.

        - `type: optional "attested_device_actor"`

          default: attested_device_actor

        - `external_client_id: string`

        - `kid_hash: string`

        - `ip_address: optional string or null`

        - `user_agent: optional string or null`

    - `display_name: string`

      The display name the administrator gave the connection.

    - `idp_connection_id: string`

      The identity provider connection that was created, e.g. "idpc_01Ab...".

    - `id: optional string`

      Unique identifier for the activity e.g. 'activity_abcd1234'

    - `created_at: optional string`

      When this activity occurred.

      format: date-time

    - `organization_id: optional string or null`

      Organization ID this activity is associated with

    - `organization_uuid: optional string or null`

      Organization UUID where the activity occurred. Null when the activity is not tied to an organization (for example, login and logout events or calls to the Compliance API).

  - `OrgIdpConnectionDeleted object`

    An identity provider connection was removed from the parent organization, along with the settings that referenced it.

    - `type: optional "org_idp_connection_deleted"`

      default: org_idp_connection_deleted

    - `actor: APIActor or UserActor or UnauthenticatedUserActor or 9 more`

      - `APIActor object`

        - `type: optional "api_actor"`

          default: api_actor

        - `api_key_id: string`

        - `ip_address: string`

        - `user_agent: string`

      - `UserActor object`

        - `type: optional "user_actor"`

          default: user_actor

        - `email_address: string`

          format: email

        - `ip_address: string`

        - `user_agent: string`

        - `user_id: string`

      - `UnauthenticatedUserActor object`

        - `type: optional "unauthenticated_user_actor"`

          default: unauthenticated_user_actor

        - `ip_address: string`

        - `user_agent: string`

        - `unauthenticated_email_address: optional string or null`

          format: email

      - `AnthropicActor object`

        - `type: optional "anthropic_actor"`

          default: anthropic_actor

        - `email_address: optional string or null`

          format: email

      - `SystemActor object`

        Automated background processing performed by Anthropic systems, acting
        without a user or customer credential.

        - `type: optional "system_actor"`

          default: system_actor

        - `service: optional string or null`

          Name of the automated process that performed the action, when known.

      - `AgentActor object`

        An agent acting under its own identity rather than a user's.

        - `type: optional "agent_actor"`

          default: agent_actor

        - `agent_id: string`

          The agent's ID, such as "cagt_01HX...".

      - `AdminAPIKeyActor object`

        - `type: optional "admin_api_key_actor"`

          default: admin_api_key_actor

        - `admin_api_key_id: string`

        - `ip_address: string`

        - `user_agent: string`

      - `ServiceAccountActor object`

        - `type: optional "service_account_actor"`

          default: service_account_actor

        - `ip_address: string`

        - `service_account_id: string`

        - `user_agent: string`

      - `ScimDirectorySyncActor object`

        - `type: optional "scim_directory_sync_actor"`

          default: scim_directory_sync_actor

        - `directory_id: string`

        - `workos_event_id: string`

        - `idp_connection_type: optional string or null`

      - `FederatedIdentityActor object`

        A federated external workload authenticated via a verified OIDC token.

        Carries the verified issuer, subject, and audience claims from the
        presented JWT.

        - `type: optional "federated_identity_actor"`

          default: federated_identity_actor

        - `issuer: string`

        - `subject: string`

        - `audience: optional array of string`

        - `ip_address: optional string or null`

        - `user_agent: optional string or null`

      - `FederatedActor object`

        An external identity asserted by a trusted provider — a cloud-provider
        gateway or a customer-registered federation issuer — acting without an
        Anthropic-provisioned account or service account.

        - `type: optional "federated_actor"`

          default: federated_actor

        - `provider: Aws or Azure or Gcp or Oidc`

          - `Aws object`

            Asserting party: the AWS account the organization is bound to.

            - `type: optional "aws"`

              default: aws

            - `account_id: string`

            - `signed_principal: string`

              The AWS-signed ARN of the IAM principal that requested the token.

          - `Azure object`

            Asserting party: the Azure subscription the organization is bound to.

            - `type: optional "azure"`

              default: azure

            - `subscription_id: string`

          - `Gcp object`

            Asserting party: the GCP project the organization is bound to.

            - `type: optional "gcp"`

              default: gcp

            - `project_number: string`

          - `Oidc object`

            Asserting party: a customer-registered OIDC federation issuer.

            - `type: optional "oidc"`

              default: oidc

            - `issuer: optional string or null`

              The federation issuer's URL. Null when the presented credential failed verification.

        - `ip_address: optional string or null`

        - `subject: optional string or null`

          The provider's verified identifier for the caller; its form depends on the provider.

        - `user_agent: optional string or null`

      - `AttestedDeviceActor object`

        An attested mobile device authenticated via Apple App Attest.

        - `type: optional "attested_device_actor"`

          default: attested_device_actor

        - `external_client_id: string`

        - `kid_hash: string`

        - `ip_address: optional string or null`

        - `user_agent: optional string or null`

    - `directory_removed: boolean`

      Whether a directory sync connection was removed with the connection.

    - `display_name: string`

      The connection's display name at the time of deletion.

    - `idp_connection_id: string`

      The identity provider connection that was deleted, e.g. "idpc_01Ab...".

    - `id: optional string`

      Unique identifier for the activity e.g. 'activity_abcd1234'

    - `created_at: optional string`

      When this activity occurred.

      format: date-time

    - `organization_id: optional string or null`

      Organization ID this activity is associated with

    - `organization_uuid: optional string or null`

      Organization UUID where the activity occurred. Null when the activity is not tied to an organization (for example, login and logout events or calls to the Compliance API).

    - `role_mappings_removed: optional array of object`

      Group-to-role mappings that were removed with the connection.

      - `idp_group_name: string`

        Name of the identity provider group the mapping matched.

      - `role: string`

        The role members of the group were given.

      - `organization_uuid: optional string or null`

        The UUID of the organization the mapping belonged to. Not set on events recorded before this field existed.

      - `organization_id: string`

        **Deprecated**

        The organization the mapping belonged to, e.g. "org_01Ab...". Deprecated: use organization_uuid instead.

    - `seat_tier_mappings_removed: optional array of object`

      Group-to-seat-tier mappings that were removed with the connection.

      - `idp_group_name: string`

        Name of the identity provider group the mapping matched.

      - `seat_tier: string`

        The seat tier members of the group were given.

      - `organization_uuid: optional string or null`

        The UUID of the organization the mapping belonged to. Not set on events recorded before this field existed.

      - `organization_id: string`

        **Deprecated**

        The organization the mapping belonged to, e.g. "org_01Ab...". Deprecated: use organization_uuid instead.

    - `unrouted_domains: optional array of string`

      Verified domains whose single sign-on was routed through this connection; they no longer route anywhere.

  - `OrgIdpConnectionUpdated object`

    An identity provider connection's settings were changed.

    - `type: optional "org_idp_connection_updated"`

      default: org_idp_connection_updated

    - `action: "renamed" or "shown_at_sign_in_changed" or "sso_restricted_to_scim_directory_members_changed" or "unspecified"`

      Which setting was changed.

      - `"renamed"`

      - `"shown_at_sign_in_changed"`

      - `"sso_restricted_to_scim_directory_members_changed"`

      - `"unspecified"`

    - `actor: APIActor or UserActor or UnauthenticatedUserActor or 9 more`

      - `APIActor object`

        - `type: optional "api_actor"`

          default: api_actor

        - `api_key_id: string`

        - `ip_address: string`

        - `user_agent: string`

      - `UserActor object`

        - `type: optional "user_actor"`

          default: user_actor

        - `email_address: string`

          format: email

        - `ip_address: string`

        - `user_agent: string`

        - `user_id: string`

      - `UnauthenticatedUserActor object`

        - `type: optional "unauthenticated_user_actor"`

          default: unauthenticated_user_actor

        - `ip_address: string`

        - `user_agent: string`

        - `unauthenticated_email_address: optional string or null`

          format: email

      - `AnthropicActor object`

        - `type: optional "anthropic_actor"`

          default: anthropic_actor

        - `email_address: optional string or null`

          format: email

      - `SystemActor object`

        Automated background processing performed by Anthropic systems, acting
        without a user or customer credential.

        - `type: optional "system_actor"`

          default: system_actor

        - `service: optional string or null`

          Name of the automated process that performed the action, when known.

      - `AgentActor object`

        An agent acting under its own identity rather than a user's.

        - `type: optional "agent_actor"`

          default: agent_actor

        - `agent_id: string`

          The agent's ID, such as "cagt_01HX...".

      - `AdminAPIKeyActor object`

        - `type: optional "admin_api_key_actor"`

          default: admin_api_key_actor

        - `admin_api_key_id: string`

        - `ip_address: string`

        - `user_agent: string`

      - `ServiceAccountActor object`

        - `type: optional "service_account_actor"`

          default: service_account_actor

        - `ip_address: string`

        - `service_account_id: string`

        - `user_agent: string`

      - `ScimDirectorySyncActor object`

        - `type: optional "scim_directory_sync_actor"`

          default: scim_directory_sync_actor

        - `directory_id: string`

        - `workos_event_id: string`

        - `idp_connection_type: optional string or null`

      - `FederatedIdentityActor object`

        A federated external workload authenticated via a verified OIDC token.

        Carries the verified issuer, subject, and audience claims from the
        presented JWT.

        - `type: optional "federated_identity_actor"`

          default: federated_identity_actor

        - `issuer: string`

        - `subject: string`

        - `audience: optional array of string`

        - `ip_address: optional string or null`

        - `user_agent: optional string or null`

      - `FederatedActor object`

        An external identity asserted by a trusted provider — a cloud-provider
        gateway or a customer-registered federation issuer — acting without an
        Anthropic-provisioned account or service account.

        - `type: optional "federated_actor"`

          default: federated_actor

        - `provider: Aws or Azure or Gcp or Oidc`

          - `Aws object`

            Asserting party: the AWS account the organization is bound to.

            - `type: optional "aws"`

              default: aws

            - `account_id: string`

            - `signed_principal: string`

              The AWS-signed ARN of the IAM principal that requested the token.

          - `Azure object`

            Asserting party: the Azure subscription the organization is bound to.

            - `type: optional "azure"`

              default: azure

            - `subscription_id: string`

          - `Gcp object`

            Asserting party: the GCP project the organization is bound to.

            - `type: optional "gcp"`

              default: gcp

            - `project_number: string`

          - `Oidc object`

            Asserting party: a customer-registered OIDC federation issuer.

            - `type: optional "oidc"`

              default: oidc

            - `issuer: optional string or null`

              The federation issuer's URL. Null when the presented credential failed verification.

        - `ip_address: optional string or null`

        - `subject: optional string or null`

          The provider's verified identifier for the caller; its form depends on the provider.

        - `user_agent: optional string or null`

      - `AttestedDeviceActor object`

        An attested mobile device authenticated via Apple App Attest.

        - `type: optional "attested_device_actor"`

          default: attested_device_actor

        - `external_client_id: string`

        - `kid_hash: string`

        - `ip_address: optional string or null`

        - `user_agent: optional string or null`

    - `display_name: string`

      The connection's display name after the change.

    - `idp_connection_id: string`

      The identity provider connection that was changed, e.g. "idpc_01Ab...".

    - `id: optional string`

      Unique identifier for the activity e.g. 'activity_abcd1234'

    - `created_at: optional string`

      When this activity occurred.

      format: date-time

    - `organization_id: optional string or null`

      Organization ID this activity is associated with

    - `organization_uuid: optional string or null`

      Organization UUID where the activity occurred. Null when the activity is not tied to an organization (for example, login and logout events or calls to the Compliance API).

    - `shown_at_sign_in: optional boolean or null`

      After the change, whether the sign-in page offers the connection. Set only when action is shown_at_sign_in_changed.

    - `sso_restricted_to_scim_directory_members: optional boolean or null`

      After the change, whether sign-in with the connection is limited to the people its SCIM directory lists as active, apart from primary owners and parent organization owners. Set only when action is sso_restricted_to_scim_directory_members_changed.

  - `OrgInviteLinkDisabled object`

    Organization invite link was disabled.

    - `type: optional "org_invite_link_disabled"`

      default: org_invite_link_disabled

    - `actor: APIActor or UserActor or UnauthenticatedUserActor or 9 more`

      - `APIActor object`

        - `type: optional "api_actor"`

          default: api_actor

        - `api_key_id: string`

        - `ip_address: string`

        - `user_agent: string`

      - `UserActor object`

        - `type: optional "user_actor"`

          default: user_actor

        - `email_address: string`

          format: email

        - `ip_address: string`

        - `user_agent: string`

        - `user_id: string`

      - `UnauthenticatedUserActor object`

        - `type: optional "unauthenticated_user_actor"`

          default: unauthenticated_user_actor

        - `ip_address: string`

        - `user_agent: string`

        - `unauthenticated_email_address: optional string or null`

          format: email

      - `AnthropicActor object`

        - `type: optional "anthropic_actor"`

          default: anthropic_actor

        - `email_address: optional string or null`

          format: email

      - `SystemActor object`

        Automated background processing performed by Anthropic systems, acting
        without a user or customer credential.

        - `type: optional "system_actor"`

          default: system_actor

        - `service: optional string or null`

          Name of the automated process that performed the action, when known.

      - `AgentActor object`

        An agent acting under its own identity rather than a user's.

        - `type: optional "agent_actor"`

          default: agent_actor

        - `agent_id: string`

          The agent's ID, such as "cagt_01HX...".

      - `AdminAPIKeyActor object`

        - `type: optional "admin_api_key_actor"`

          default: admin_api_key_actor

        - `admin_api_key_id: string`

        - `ip_address: string`

        - `user_agent: string`

      - `ServiceAccountActor object`

        - `type: optional "service_account_actor"`

          default: service_account_actor

        - `ip_address: string`

        - `service_account_id: string`

        - `user_agent: string`

      - `ScimDirectorySyncActor object`

        - `type: optional "scim_directory_sync_actor"`

          default: scim_directory_sync_actor

        - `directory_id: string`

        - `workos_event_id: string`

        - `idp_connection_type: optional string or null`

      - `FederatedIdentityActor object`

        A federated external workload authenticated via a verified OIDC token.

        Carries the verified issuer, subject, and audience claims from the
        presented JWT.

        - `type: optional "federated_identity_actor"`

          default: federated_identity_actor

        - `issuer: string`

        - `subject: string`

        - `audience: optional array of string`

        - `ip_address: optional string or null`

        - `user_agent: optional string or null`

      - `FederatedActor object`

        An external identity asserted by a trusted provider — a cloud-provider
        gateway or a customer-registered federation issuer — acting without an
        Anthropic-provisioned account or service account.

        - `type: optional "federated_actor"`

          default: federated_actor

        - `provider: Aws or Azure or Gcp or Oidc`

          - `Aws object`

            Asserting party: the AWS account the organization is bound to.

            - `type: optional "aws"`

              default: aws

            - `account_id: string`

            - `signed_principal: string`

              The AWS-signed ARN of the IAM principal that requested the token.

          - `Azure object`

            Asserting party: the Azure subscription the organization is bound to.

            - `type: optional "azure"`

              default: azure

            - `subscription_id: string`

          - `Gcp object`

            Asserting party: the GCP project the organization is bound to.

            - `type: optional "gcp"`

              default: gcp

            - `project_number: string`

          - `Oidc object`

            Asserting party: a customer-registered OIDC federation issuer.

            - `type: optional "oidc"`

              default: oidc

            - `issuer: optional string or null`

              The federation issuer's URL. Null when the presented credential failed verification.

        - `ip_address: optional string or null`

        - `subject: optional string or null`

          The provider's verified identifier for the caller; its form depends on the provider.

        - `user_agent: optional string or null`

      - `AttestedDeviceActor object`

        An attested mobile device authenticated via Apple App Attest.

        - `type: optional "attested_device_actor"`

          default: attested_device_actor

        - `external_client_id: string`

        - `kid_hash: string`

        - `ip_address: optional string or null`

        - `user_agent: optional string or null`

    - `id: optional string`

      Unique identifier for the activity e.g. 'activity_abcd1234'

    - `created_at: optional string`

      When this activity occurred.

      format: date-time

    - `organization_id: optional string or null`

      Organization ID this activity is associated with

    - `organization_uuid: optional string or null`

      Organization UUID where the activity occurred. Null when the activity is not tied to an organization (for example, login and logout events or calls to the Compliance API).

  - `OrgInviteLinkGenerated object`

    Organization invite link was generated.

    - `type: optional "org_invite_link_generated"`

      default: org_invite_link_generated

    - `actor: APIActor or UserActor or UnauthenticatedUserActor or 9 more`

      - `APIActor object`

        - `type: optional "api_actor"`

          default: api_actor

        - `api_key_id: string`

        - `ip_address: string`

        - `user_agent: string`

      - `UserActor object`

        - `type: optional "user_actor"`

          default: user_actor

        - `email_address: string`

          format: email

        - `ip_address: string`

        - `user_agent: string`

        - `user_id: string`

      - `UnauthenticatedUserActor object`

        - `type: optional "unauthenticated_user_actor"`

          default: unauthenticated_user_actor

        - `ip_address: string`

        - `user_agent: string`

        - `unauthenticated_email_address: optional string or null`

          format: email

      - `AnthropicActor object`

        - `type: optional "anthropic_actor"`

          default: anthropic_actor

        - `email_address: optional string or null`

          format: email

      - `SystemActor object`

        Automated background processing performed by Anthropic systems, acting
        without a user or customer credential.

        - `type: optional "system_actor"`

          default: system_actor

        - `service: optional string or null`

          Name of the automated process that performed the action, when known.

      - `AgentActor object`

        An agent acting under its own identity rather than a user's.

        - `type: optional "agent_actor"`

          default: agent_actor

        - `agent_id: string`

          The agent's ID, such as "cagt_01HX...".

      - `AdminAPIKeyActor object`

        - `type: optional "admin_api_key_actor"`

          default: admin_api_key_actor

        - `admin_api_key_id: string`

        - `ip_address: string`

        - `user_agent: string`

      - `ServiceAccountActor object`

        - `type: optional "service_account_actor"`

          default: service_account_actor

        - `ip_address: string`

        - `service_account_id: string`

        - `user_agent: string`

      - `ScimDirectorySyncActor object`

        - `type: optional "scim_directory_sync_actor"`

          default: scim_directory_sync_actor

        - `directory_id: string`

        - `workos_event_id: string`

        - `idp_connection_type: optional string or null`

      - `FederatedIdentityActor object`

        A federated external workload authenticated via a verified OIDC token.

        Carries the verified issuer, subject, and audience claims from the
        presented JWT.

        - `type: optional "federated_identity_actor"`

          default: federated_identity_actor

        - `issuer: string`

        - `subject: string`

        - `audience: optional array of string`

        - `ip_address: optional string or null`

        - `user_agent: optional string or null`

      - `FederatedActor object`

        An external identity asserted by a trusted provider — a cloud-provider
        gateway or a customer-registered federation issuer — acting without an
        Anthropic-provisioned account or service account.

        - `type: optional "federated_actor"`

          default: federated_actor

        - `provider: Aws or Azure or Gcp or Oidc`

          - `Aws object`

            Asserting party: the AWS account the organization is bound to.

            - `type: optional "aws"`

              default: aws

            - `account_id: string`

            - `signed_principal: string`

              The AWS-signed ARN of the IAM principal that requested the token.

          - `Azure object`

            Asserting party: the Azure subscription the organization is bound to.

            - `type: optional "azure"`

              default: azure

            - `subscription_id: string`

          - `Gcp object`

            Asserting party: the GCP project the organization is bound to.

            - `type: optional "gcp"`

              default: gcp

            - `project_number: string`

          - `Oidc object`

            Asserting party: a customer-registered OIDC federation issuer.

            - `type: optional "oidc"`

              default: oidc

            - `issuer: optional string or null`

              The federation issuer's URL. Null when the presented credential failed verification.

        - `ip_address: optional string or null`

        - `subject: optional string or null`

          The provider's verified identifier for the caller; its form depends on the provider.

        - `user_agent: optional string or null`

      - `AttestedDeviceActor object`

        An attested mobile device authenticated via Apple App Attest.

        - `type: optional "attested_device_actor"`

          default: attested_device_actor

        - `external_client_id: string`

        - `kid_hash: string`

        - `ip_address: optional string or null`

        - `user_agent: optional string or null`

    - `id: optional string`

      Unique identifier for the activity e.g. 'activity_abcd1234'

    - `created_at: optional string`

      When this activity occurred.

      format: date-time

    - `organization_id: optional string or null`

      Organization ID this activity is associated with

    - `organization_uuid: optional string or null`

      Organization UUID where the activity occurred. Null when the activity is not tied to an organization (for example, login and logout events or calls to the Compliance API).

  - `OrgInviteLinkRegenerated object`

    Organization invite link was regenerated (previous link invalidated).

    - `type: optional "org_invite_link_regenerated"`

      default: org_invite_link_regenerated

    - `actor: APIActor or UserActor or UnauthenticatedUserActor or 9 more`

      - `APIActor object`

        - `type: optional "api_actor"`

          default: api_actor

        - `api_key_id: string`

        - `ip_address: string`

        - `user_agent: string`

      - `UserActor object`

        - `type: optional "user_actor"`

          default: user_actor

        - `email_address: string`

          format: email

        - `ip_address: string`

        - `user_agent: string`

        - `user_id: string`

      - `UnauthenticatedUserActor object`

        - `type: optional "unauthenticated_user_actor"`

          default: unauthenticated_user_actor

        - `ip_address: string`

        - `user_agent: string`

        - `unauthenticated_email_address: optional string or null`

          format: email

      - `AnthropicActor object`

        - `type: optional "anthropic_actor"`

          default: anthropic_actor

        - `email_address: optional string or null`

          format: email

      - `SystemActor object`

        Automated background processing performed by Anthropic systems, acting
        without a user or customer credential.

        - `type: optional "system_actor"`

          default: system_actor

        - `service: optional string or null`

          Name of the automated process that performed the action, when known.

      - `AgentActor object`

        An agent acting under its own identity rather than a user's.

        - `type: optional "agent_actor"`

          default: agent_actor

        - `agent_id: string`

          The agent's ID, such as "cagt_01HX...".

      - `AdminAPIKeyActor object`

        - `type: optional "admin_api_key_actor"`

          default: admin_api_key_actor

        - `admin_api_key_id: string`

        - `ip_address: string`

        - `user_agent: string`

      - `ServiceAccountActor object`

        - `type: optional "service_account_actor"`

          default: service_account_actor

        - `ip_address: string`

        - `service_account_id: string`

        - `user_agent: string`

      - `ScimDirectorySyncActor object`

        - `type: optional "scim_directory_sync_actor"`

          default: scim_directory_sync_actor

        - `directory_id: string`

        - `workos_event_id: string`

        - `idp_connection_type: optional string or null`

      - `FederatedIdentityActor object`

        A federated external workload authenticated via a verified OIDC token.

        Carries the verified issuer, subject, and audience claims from the
        presented JWT.

        - `type: optional "federated_identity_actor"`

          default: federated_identity_actor

        - `issuer: string`

        - `subject: string`

        - `audience: optional array of string`

        - `ip_address: optional string or null`

        - `user_agent: optional string or null`

      - `FederatedActor object`

        An external identity asserted by a trusted provider — a cloud-provider
        gateway or a customer-registered federation issuer — acting without an
        Anthropic-provisioned account or service account.

        - `type: optional "federated_actor"`

          default: federated_actor

        - `provider: Aws or Azure or Gcp or Oidc`

          - `Aws object`

            Asserting party: the AWS account the organization is bound to.

            - `type: optional "aws"`

              default: aws

            - `account_id: string`

            - `signed_principal: string`

              The AWS-signed ARN of the IAM principal that requested the token.

          - `Azure object`

            Asserting party: the Azure subscription the organization is bound to.

            - `type: optional "azure"`

              default: azure

            - `subscription_id: string`

          - `Gcp object`

            Asserting party: the GCP project the organization is bound to.

            - `type: optional "gcp"`

              default: gcp

            - `project_number: string`

          - `Oidc object`

            Asserting party: a customer-registered OIDC federation issuer.

            - `type: optional "oidc"`

              default: oidc

            - `issuer: optional string or null`

              The federation issuer's URL. Null when the presented credential failed verification.

        - `ip_address: optional string or null`

        - `subject: optional string or null`

          The provider's verified identifier for the caller; its form depends on the provider.

        - `user_agent: optional string or null`

      - `AttestedDeviceActor object`

        An attested mobile device authenticated via Apple App Attest.

        - `type: optional "attested_device_actor"`

          default: attested_device_actor

        - `external_client_id: string`

        - `kid_hash: string`

        - `ip_address: optional string or null`

        - `user_agent: optional string or null`

    - `id: optional string`

      Unique identifier for the activity e.g. 'activity_abcd1234'

    - `created_at: optional string`

      When this activity occurred.

      format: date-time

    - `organization_id: optional string or null`

      Organization ID this activity is associated with

    - `organization_uuid: optional string or null`

      Organization UUID where the activity occurred. Null when the activity is not tied to an organization (for example, login and logout events or calls to the Compliance API).

  - `OrgInviteViewed object`

    An organization invite was viewed.

    - `type: optional "org_invite_viewed"`

      default: org_invite_viewed

    - `actor: APIActor or UserActor or UnauthenticatedUserActor or 9 more`

      - `APIActor object`

        - `type: optional "api_actor"`

          default: api_actor

        - `api_key_id: string`

        - `ip_address: string`

        - `user_agent: string`

      - `UserActor object`

        - `type: optional "user_actor"`

          default: user_actor

        - `email_address: string`

          format: email

        - `ip_address: string`

        - `user_agent: string`

        - `user_id: string`

      - `UnauthenticatedUserActor object`

        - `type: optional "unauthenticated_user_actor"`

          default: unauthenticated_user_actor

        - `ip_address: string`

        - `user_agent: string`

        - `unauthenticated_email_address: optional string or null`

          format: email

      - `AnthropicActor object`

        - `type: optional "anthropic_actor"`

          default: anthropic_actor

        - `email_address: optional string or null`

          format: email

      - `SystemActor object`

        Automated background processing performed by Anthropic systems, acting
        without a user or customer credential.

        - `type: optional "system_actor"`

          default: system_actor

        - `service: optional string or null`

          Name of the automated process that performed the action, when known.

      - `AgentActor object`

        An agent acting under its own identity rather than a user's.

        - `type: optional "agent_actor"`

          default: agent_actor

        - `agent_id: string`

          The agent's ID, such as "cagt_01HX...".

      - `AdminAPIKeyActor object`

        - `type: optional "admin_api_key_actor"`

          default: admin_api_key_actor

        - `admin_api_key_id: string`

        - `ip_address: string`

        - `user_agent: string`

      - `ServiceAccountActor object`

        - `type: optional "service_account_actor"`

          default: service_account_actor

        - `ip_address: string`

        - `service_account_id: string`

        - `user_agent: string`

      - `ScimDirectorySyncActor object`

        - `type: optional "scim_directory_sync_actor"`

          default: scim_directory_sync_actor

        - `directory_id: string`

        - `workos_event_id: string`

        - `idp_connection_type: optional string or null`

      - `FederatedIdentityActor object`

        A federated external workload authenticated via a verified OIDC token.

        Carries the verified issuer, subject, and audience claims from the
        presented JWT.

        - `type: optional "federated_identity_actor"`

          default: federated_identity_actor

        - `issuer: string`

        - `subject: string`

        - `audience: optional array of string`

        - `ip_address: optional string or null`

        - `user_agent: optional string or null`

      - `FederatedActor object`

        An external identity asserted by a trusted provider — a cloud-provider
        gateway or a customer-registered federation issuer — acting without an
        Anthropic-provisioned account or service account.

        - `type: optional "federated_actor"`

          default: federated_actor

        - `provider: Aws or Azure or Gcp or Oidc`

          - `Aws object`

            Asserting party: the AWS account the organization is bound to.

            - `type: optional "aws"`

              default: aws

            - `account_id: string`

            - `signed_principal: string`

              The AWS-signed ARN of the IAM principal that requested the token.

          - `Azure object`

            Asserting party: the Azure subscription the organization is bound to.

            - `type: optional "azure"`

              default: azure

            - `subscription_id: string`

          - `Gcp object`

            Asserting party: the GCP project the organization is bound to.

            - `type: optional "gcp"`

              default: gcp

            - `project_number: string`

          - `Oidc object`

            Asserting party: a customer-registered OIDC federation issuer.

            - `type: optional "oidc"`

              default: oidc

            - `issuer: optional string or null`

              The federation issuer's URL. Null when the presented credential failed verification.

        - `ip_address: optional string or null`

        - `subject: optional string or null`

          The provider's verified identifier for the caller; its form depends on the provider.

        - `user_agent: optional string or null`

      - `AttestedDeviceActor object`

        An attested mobile device authenticated via Apple App Attest.

        - `type: optional "attested_device_actor"`

          default: attested_device_actor

        - `external_client_id: string`

        - `kid_hash: string`

        - `ip_address: optional string or null`

        - `user_agent: optional string or null`

    - `invite_id: string`

      Tagged ID of the viewed invite

    - `id: optional string`

      Unique identifier for the activity e.g. 'activity_abcd1234'

    - `created_at: optional string`

      When this activity occurred.

      format: date-time

    - `organization_id: optional string or null`

      Organization ID this activity is associated with

    - `organization_uuid: optional string or null`

      Organization UUID where the activity occurred. Null when the activity is not tied to an organization (for example, login and logout events or calls to the Compliance API).

  - `OrgInvitesListed object`

    Organization invites were listed.

    - `type: optional "org_invites_listed"`

      default: org_invites_listed

    - `actor: APIActor or UserActor or UnauthenticatedUserActor or 9 more`

      - `APIActor object`

        - `type: optional "api_actor"`

          default: api_actor

        - `api_key_id: string`

        - `ip_address: string`

        - `user_agent: string`

      - `UserActor object`

        - `type: optional "user_actor"`

          default: user_actor

        - `email_address: string`

          format: email

        - `ip_address: string`

        - `user_agent: string`

        - `user_id: string`

      - `UnauthenticatedUserActor object`

        - `type: optional "unauthenticated_user_actor"`

          default: unauthenticated_user_actor

        - `ip_address: string`

        - `user_agent: string`

        - `unauthenticated_email_address: optional string or null`

          format: email

      - `AnthropicActor object`

        - `type: optional "anthropic_actor"`

          default: anthropic_actor

        - `email_address: optional string or null`

          format: email

      - `SystemActor object`

        Automated background processing performed by Anthropic systems, acting
        without a user or customer credential.

        - `type: optional "system_actor"`

          default: system_actor

        - `service: optional string or null`

          Name of the automated process that performed the action, when known.

      - `AgentActor object`

        An agent acting under its own identity rather than a user's.

        - `type: optional "agent_actor"`

          default: agent_actor

        - `agent_id: string`

          The agent's ID, such as "cagt_01HX...".

      - `AdminAPIKeyActor object`

        - `type: optional "admin_api_key_actor"`

          default: admin_api_key_actor

        - `admin_api_key_id: string`

        - `ip_address: string`

        - `user_agent: string`

      - `ServiceAccountActor object`

        - `type: optional "service_account_actor"`

          default: service_account_actor

        - `ip_address: string`

        - `service_account_id: string`

        - `user_agent: string`

      - `ScimDirectorySyncActor object`

        - `type: optional "scim_directory_sync_actor"`

          default: scim_directory_sync_actor

        - `directory_id: string`

        - `workos_event_id: string`

        - `idp_connection_type: optional string or null`

      - `FederatedIdentityActor object`

        A federated external workload authenticated via a verified OIDC token.

        Carries the verified issuer, subject, and audience claims from the
        presented JWT.

        - `type: optional "federated_identity_actor"`

          default: federated_identity_actor

        - `issuer: string`

        - `subject: string`

        - `audience: optional array of string`

        - `ip_address: optional string or null`

        - `user_agent: optional string or null`

      - `FederatedActor object`

        An external identity asserted by a trusted provider — a cloud-provider
        gateway or a customer-registered federation issuer — acting without an
        Anthropic-provisioned account or service account.

        - `type: optional "federated_actor"`

          default: federated_actor

        - `provider: Aws or Azure or Gcp or Oidc`

          - `Aws object`

            Asserting party: the AWS account the organization is bound to.

            - `type: optional "aws"`

              default: aws

            - `account_id: string`

            - `signed_principal: string`

              The AWS-signed ARN of the IAM principal that requested the token.

          - `Azure object`

            Asserting party: the Azure subscription the organization is bound to.

            - `type: optional "azure"`

              default: azure

            - `subscription_id: string`

          - `Gcp object`

            Asserting party: the GCP project the organization is bound to.

            - `type: optional "gcp"`

              default: gcp

            - `project_number: string`

          - `Oidc object`

            Asserting party: a customer-registered OIDC federation issuer.

            - `type: optional "oidc"`

              default: oidc

            - `issuer: optional string or null`

              The federation issuer's URL. Null when the presented credential failed verification.

        - `ip_address: optional string or null`

        - `subject: optional string or null`

          The provider's verified identifier for the caller; its form depends on the provider.

        - `user_agent: optional string or null`

      - `AttestedDeviceActor object`

        An attested mobile device authenticated via Apple App Attest.

        - `type: optional "attested_device_actor"`

          default: attested_device_actor

        - `external_client_id: string`

        - `kid_hash: string`

        - `ip_address: optional string or null`

        - `user_agent: optional string or null`

    - `id: optional string`

      Unique identifier for the activity e.g. 'activity_abcd1234'

    - `created_at: optional string`

      When this activity occurred.

      format: date-time

    - `organization_id: optional string or null`

      Organization ID this activity is associated with

    - `organization_uuid: optional string or null`

      Organization UUID where the activity occurred. Null when the activity is not tied to an organization (for example, login and logout events or calls to the Compliance API).

  - `OrgJoinProposalDecided object`

    Approve or reject decision on a parent-org join proposal.

    - `type: optional "org_join_proposal_decided"`

      default: org_join_proposal_decided

    - `actor: APIActor or UserActor or UnauthenticatedUserActor or 9 more`

      - `APIActor object`

        - `type: optional "api_actor"`

          default: api_actor

        - `api_key_id: string`

        - `ip_address: string`

        - `user_agent: string`

      - `UserActor object`

        - `type: optional "user_actor"`

          default: user_actor

        - `email_address: string`

          format: email

        - `ip_address: string`

        - `user_agent: string`

        - `user_id: string`

      - `UnauthenticatedUserActor object`

        - `type: optional "unauthenticated_user_actor"`

          default: unauthenticated_user_actor

        - `ip_address: string`

        - `user_agent: string`

        - `unauthenticated_email_address: optional string or null`

          format: email

      - `AnthropicActor object`

        - `type: optional "anthropic_actor"`

          default: anthropic_actor

        - `email_address: optional string or null`

          format: email

      - `SystemActor object`

        Automated background processing performed by Anthropic systems, acting
        without a user or customer credential.

        - `type: optional "system_actor"`

          default: system_actor

        - `service: optional string or null`

          Name of the automated process that performed the action, when known.

      - `AgentActor object`

        An agent acting under its own identity rather than a user's.

        - `type: optional "agent_actor"`

          default: agent_actor

        - `agent_id: string`

          The agent's ID, such as "cagt_01HX...".

      - `AdminAPIKeyActor object`

        - `type: optional "admin_api_key_actor"`

          default: admin_api_key_actor

        - `admin_api_key_id: string`

        - `ip_address: string`

        - `user_agent: string`

      - `ServiceAccountActor object`

        - `type: optional "service_account_actor"`

          default: service_account_actor

        - `ip_address: string`

        - `service_account_id: string`

        - `user_agent: string`

      - `ScimDirectorySyncActor object`

        - `type: optional "scim_directory_sync_actor"`

          default: scim_directory_sync_actor

        - `directory_id: string`

        - `workos_event_id: string`

        - `idp_connection_type: optional string or null`

      - `FederatedIdentityActor object`

        A federated external workload authenticated via a verified OIDC token.

        Carries the verified issuer, subject, and audience claims from the
        presented JWT.

        - `type: optional "federated_identity_actor"`

          default: federated_identity_actor

        - `issuer: string`

        - `subject: string`

        - `audience: optional array of string`

        - `ip_address: optional string or null`

        - `user_agent: optional string or null`

      - `FederatedActor object`

        An external identity asserted by a trusted provider — a cloud-provider
        gateway or a customer-registered federation issuer — acting without an
        Anthropic-provisioned account or service account.

        - `type: optional "federated_actor"`

          default: federated_actor

        - `provider: Aws or Azure or Gcp or Oidc`

          - `Aws object`

            Asserting party: the AWS account the organization is bound to.

            - `type: optional "aws"`

              default: aws

            - `account_id: string`

            - `signed_principal: string`

              The AWS-signed ARN of the IAM principal that requested the token.

          - `Azure object`

            Asserting party: the Azure subscription the organization is bound to.

            - `type: optional "azure"`

              default: azure

            - `subscription_id: string`

          - `Gcp object`

            Asserting party: the GCP project the organization is bound to.

            - `type: optional "gcp"`

              default: gcp

            - `project_number: string`

          - `Oidc object`

            Asserting party: a customer-registered OIDC federation issuer.

            - `type: optional "oidc"`

              default: oidc

            - `issuer: optional string or null`

              The federation issuer's URL. Null when the presented credential failed verification.

        - `ip_address: optional string or null`

        - `subject: optional string or null`

          The provider's verified identifier for the caller; its form depends on the provider.

        - `user_agent: optional string or null`

      - `AttestedDeviceActor object`

        An attested mobile device authenticated via Apple App Attest.

        - `type: optional "attested_device_actor"`

          default: attested_device_actor

        - `external_client_id: string`

        - `kid_hash: string`

        - `ip_address: optional string or null`

        - `user_agent: optional string or null`

    - `approved: boolean`

    - `id: optional string`

      Unique identifier for the activity e.g. 'activity_abcd1234'

    - `created_at: optional string`

      When this activity occurred.

      format: date-time

    - `incoming_organization_uuid: optional string or null`

      The UUID of the organization proposed to join the parent organization. Not set on events recorded before this field existed.

    - `organization_id: optional string or null`

      Organization ID this activity is associated with

    - `organization_uuid: optional string or null`

      Organization UUID where the activity occurred. Null when the activity is not tied to an organization (for example, login and logout events or calls to the Compliance API).

    - `incoming_organization_id: optional string or null`

      **Deprecated**

      The organization proposed to join the parent organization, e.g. "org_01HX...". Not set on events recorded before this field existed. Deprecated: use incoming_organization_uuid instead.

  - `OrgJoinRequestApproved object`

    Admin approved a join request.

    - `type: optional "org_join_request_approved"`

      default: org_join_request_approved

    - `actor: APIActor or UserActor or UnauthenticatedUserActor or 9 more`

      - `APIActor object`

        - `type: optional "api_actor"`

          default: api_actor

        - `api_key_id: string`

        - `ip_address: string`

        - `user_agent: string`

      - `UserActor object`

        - `type: optional "user_actor"`

          default: user_actor

        - `email_address: string`

          format: email

        - `ip_address: string`

        - `user_agent: string`

        - `user_id: string`

      - `UnauthenticatedUserActor object`

        - `type: optional "unauthenticated_user_actor"`

          default: unauthenticated_user_actor

        - `ip_address: string`

        - `user_agent: string`

        - `unauthenticated_email_address: optional string or null`

          format: email

      - `AnthropicActor object`

        - `type: optional "anthropic_actor"`

          default: anthropic_actor

        - `email_address: optional string or null`

          format: email

      - `SystemActor object`

        Automated background processing performed by Anthropic systems, acting
        without a user or customer credential.

        - `type: optional "system_actor"`

          default: system_actor

        - `service: optional string or null`

          Name of the automated process that performed the action, when known.

      - `AgentActor object`

        An agent acting under its own identity rather than a user's.

        - `type: optional "agent_actor"`

          default: agent_actor

        - `agent_id: string`

          The agent's ID, such as "cagt_01HX...".

      - `AdminAPIKeyActor object`

        - `type: optional "admin_api_key_actor"`

          default: admin_api_key_actor

        - `admin_api_key_id: string`

        - `ip_address: string`

        - `user_agent: string`

      - `ServiceAccountActor object`

        - `type: optional "service_account_actor"`

          default: service_account_actor

        - `ip_address: string`

        - `service_account_id: string`

        - `user_agent: string`

      - `ScimDirectorySyncActor object`

        - `type: optional "scim_directory_sync_actor"`

          default: scim_directory_sync_actor

        - `directory_id: string`

        - `workos_event_id: string`

        - `idp_connection_type: optional string or null`

      - `FederatedIdentityActor object`

        A federated external workload authenticated via a verified OIDC token.

        Carries the verified issuer, subject, and audience claims from the
        presented JWT.

        - `type: optional "federated_identity_actor"`

          default: federated_identity_actor

        - `issuer: string`

        - `subject: string`

        - `audience: optional array of string`

        - `ip_address: optional string or null`

        - `user_agent: optional string or null`

      - `FederatedActor object`

        An external identity asserted by a trusted provider — a cloud-provider
        gateway or a customer-registered federation issuer — acting without an
        Anthropic-provisioned account or service account.

        - `type: optional "federated_actor"`

          default: federated_actor

        - `provider: Aws or Azure or Gcp or Oidc`

          - `Aws object`

            Asserting party: the AWS account the organization is bound to.

            - `type: optional "aws"`

              default: aws

            - `account_id: string`

            - `signed_principal: string`

              The AWS-signed ARN of the IAM principal that requested the token.

          - `Azure object`

            Asserting party: the Azure subscription the organization is bound to.

            - `type: optional "azure"`

              default: azure

            - `subscription_id: string`

          - `Gcp object`

            Asserting party: the GCP project the organization is bound to.

            - `type: optional "gcp"`

              default: gcp

            - `project_number: string`

          - `Oidc object`

            Asserting party: a customer-registered OIDC federation issuer.

            - `type: optional "oidc"`

              default: oidc

            - `issuer: optional string or null`

              The federation issuer's URL. Null when the presented credential failed verification.

        - `ip_address: optional string or null`

        - `subject: optional string or null`

          The provider's verified identifier for the caller; its form depends on the provider.

        - `user_agent: optional string or null`

      - `AttestedDeviceActor object`

        An attested mobile device authenticated via Apple App Attest.

        - `type: optional "attested_device_actor"`

          default: attested_device_actor

        - `external_client_id: string`

        - `kid_hash: string`

        - `ip_address: optional string or null`

        - `user_agent: optional string or null`

    - `id: optional string`

      Unique identifier for the activity e.g. 'activity_abcd1234'

    - `created_at: optional string`

      When this activity occurred.

      format: date-time

    - `organization_id: optional string or null`

      Organization ID this activity is associated with

    - `organization_uuid: optional string or null`

      Organization UUID where the activity occurred. Null when the activity is not tied to an organization (for example, login and logout events or calls to the Compliance API).

  - `OrgJoinRequestCreated object`

    User requested to join an organization.

    - `type: optional "org_join_request_created"`

      default: org_join_request_created

    - `actor: APIActor or UserActor or UnauthenticatedUserActor or 9 more`

      - `APIActor object`

        - `type: optional "api_actor"`

          default: api_actor

        - `api_key_id: string`

        - `ip_address: string`

        - `user_agent: string`

      - `UserActor object`

        - `type: optional "user_actor"`

          default: user_actor

        - `email_address: string`

          format: email

        - `ip_address: string`

        - `user_agent: string`

        - `user_id: string`

      - `UnauthenticatedUserActor object`

        - `type: optional "unauthenticated_user_actor"`

          default: unauthenticated_user_actor

        - `ip_address: string`

        - `user_agent: string`

        - `unauthenticated_email_address: optional string or null`

          format: email

      - `AnthropicActor object`

        - `type: optional "anthropic_actor"`

          default: anthropic_actor

        - `email_address: optional string or null`

          format: email

      - `SystemActor object`

        Automated background processing performed by Anthropic systems, acting
        without a user or customer credential.

        - `type: optional "system_actor"`

          default: system_actor

        - `service: optional string or null`

          Name of the automated process that performed the action, when known.

      - `AgentActor object`

        An agent acting under its own identity rather than a user's.

        - `type: optional "agent_actor"`

          default: agent_actor

        - `agent_id: string`

          The agent's ID, such as "cagt_01HX...".

      - `AdminAPIKeyActor object`

        - `type: optional "admin_api_key_actor"`

          default: admin_api_key_actor

        - `admin_api_key_id: string`

        - `ip_address: string`

        - `user_agent: string`

      - `ServiceAccountActor object`

        - `type: optional "service_account_actor"`

          default: service_account_actor

        - `ip_address: string`

        - `service_account_id: string`

        - `user_agent: string`

      - `ScimDirectorySyncActor object`

        - `type: optional "scim_directory_sync_actor"`

          default: scim_directory_sync_actor

        - `directory_id: string`

        - `workos_event_id: string`

        - `idp_connection_type: optional string or null`

      - `FederatedIdentityActor object`

        A federated external workload authenticated via a verified OIDC token.

        Carries the verified issuer, subject, and audience claims from the
        presented JWT.

        - `type: optional "federated_identity_actor"`

          default: federated_identity_actor

        - `issuer: string`

        - `subject: string`

        - `audience: optional array of string`

        - `ip_address: optional string or null`

        - `user_agent: optional string or null`

      - `FederatedActor object`

        An external identity asserted by a trusted provider — a cloud-provider
        gateway or a customer-registered federation issuer — acting without an
        Anthropic-provisioned account or service account.

        - `type: optional "federated_actor"`

          default: federated_actor

        - `provider: Aws or Azure or Gcp or Oidc`

          - `Aws object`

            Asserting party: the AWS account the organization is bound to.

            - `type: optional "aws"`

              default: aws

            - `account_id: string`

            - `signed_principal: string`

              The AWS-signed ARN of the IAM principal that requested the token.

          - `Azure object`

            Asserting party: the Azure subscription the organization is bound to.

            - `type: optional "azure"`

              default: azure

            - `subscription_id: string`

          - `Gcp object`

            Asserting party: the GCP project the organization is bound to.

            - `type: optional "gcp"`

              default: gcp

            - `project_number: string`

          - `Oidc object`

            Asserting party: a customer-registered OIDC federation issuer.

            - `type: optional "oidc"`

              default: oidc

            - `issuer: optional string or null`

              The federation issuer's URL. Null when the presented credential failed verification.

        - `ip_address: optional string or null`

        - `subject: optional string or null`

          The provider's verified identifier for the caller; its form depends on the provider.

        - `user_agent: optional string or null`

      - `AttestedDeviceActor object`

        An attested mobile device authenticated via Apple App Attest.

        - `type: optional "attested_device_actor"`

          default: attested_device_actor

        - `external_client_id: string`

        - `kid_hash: string`

        - `ip_address: optional string or null`

        - `user_agent: optional string or null`

    - `id: optional string`

      Unique identifier for the activity e.g. 'activity_abcd1234'

    - `created_at: optional string`

      When this activity occurred.

      format: date-time

    - `organization_id: optional string or null`

      Organization ID this activity is associated with

    - `organization_uuid: optional string or null`

      Organization UUID where the activity occurred. Null when the activity is not tied to an organization (for example, login and logout events or calls to the Compliance API).

  - `OrgJoinRequestDismissed object`

    Admin dismissed a join request.

    - `type: optional "org_join_request_dismissed"`

      default: org_join_request_dismissed

    - `actor: APIActor or UserActor or UnauthenticatedUserActor or 9 more`

      - `APIActor object`

        - `type: optional "api_actor"`

          default: api_actor

        - `api_key_id: string`

        - `ip_address: string`

        - `user_agent: string`

      - `UserActor object`

        - `type: optional "user_actor"`

          default: user_actor

        - `email_address: string`

          format: email

        - `ip_address: string`

        - `user_agent: string`

        - `user_id: string`

      - `UnauthenticatedUserActor object`

        - `type: optional "unauthenticated_user_actor"`

          default: unauthenticated_user_actor

        - `ip_address: string`

        - `user_agent: string`

        - `unauthenticated_email_address: optional string or null`

          format: email

      - `AnthropicActor object`

        - `type: optional "anthropic_actor"`

          default: anthropic_actor

        - `email_address: optional string or null`

          format: email

      - `SystemActor object`

        Automated background processing performed by Anthropic systems, acting
        without a user or customer credential.

        - `type: optional "system_actor"`

          default: system_actor

        - `service: optional string or null`

          Name of the automated process that performed the action, when known.

      - `AgentActor object`

        An agent acting under its own identity rather than a user's.

        - `type: optional "agent_actor"`

          default: agent_actor

        - `agent_id: string`

          The agent's ID, such as "cagt_01HX...".

      - `AdminAPIKeyActor object`

        - `type: optional "admin_api_key_actor"`

          default: admin_api_key_actor

        - `admin_api_key_id: string`

        - `ip_address: string`

        - `user_agent: string`

      - `ServiceAccountActor object`

        - `type: optional "service_account_actor"`

          default: service_account_actor

        - `ip_address: string`

        - `service_account_id: string`

        - `user_agent: string`

      - `ScimDirectorySyncActor object`

        - `type: optional "scim_directory_sync_actor"`

          default: scim_directory_sync_actor

        - `directory_id: string`

        - `workos_event_id: string`

        - `idp_connection_type: optional string or null`

      - `FederatedIdentityActor object`

        A federated external workload authenticated via a verified OIDC token.

        Carries the verified issuer, subject, and audience claims from the
        presented JWT.

        - `type: optional "federated_identity_actor"`

          default: federated_identity_actor

        - `issuer: string`

        - `subject: string`

        - `audience: optional array of string`

        - `ip_address: optional string or null`

        - `user_agent: optional string or null`

      - `FederatedActor object`

        An external identity asserted by a trusted provider — a cloud-provider
        gateway or a customer-registered federation issuer — acting without an
        Anthropic-provisioned account or service account.

        - `type: optional "federated_actor"`

          default: federated_actor

        - `provider: Aws or Azure or Gcp or Oidc`

          - `Aws object`

            Asserting party: the AWS account the organization is bound to.

            - `type: optional "aws"`

              default: aws

            - `account_id: string`

            - `signed_principal: string`

              The AWS-signed ARN of the IAM principal that requested the token.

          - `Azure object`

            Asserting party: the Azure subscription the organization is bound to.

            - `type: optional "azure"`

              default: azure

            - `subscription_id: string`

          - `Gcp object`

            Asserting party: the GCP project the organization is bound to.

            - `type: optional "gcp"`

              default: gcp

            - `project_number: string`

          - `Oidc object`

            Asserting party: a customer-registered OIDC federation issuer.

            - `type: optional "oidc"`

              default: oidc

            - `issuer: optional string or null`

              The federation issuer's URL. Null when the presented credential failed verification.

        - `ip_address: optional string or null`

        - `subject: optional string or null`

          The provider's verified identifier for the caller; its form depends on the provider.

        - `user_agent: optional string or null`

      - `AttestedDeviceActor object`

        An attested mobile device authenticated via Apple App Attest.

        - `type: optional "attested_device_actor"`

          default: attested_device_actor

        - `external_client_id: string`

        - `kid_hash: string`

        - `ip_address: optional string or null`

        - `user_agent: optional string or null`

    - `id: optional string`

      Unique identifier for the activity e.g. 'activity_abcd1234'

    - `created_at: optional string`

      When this activity occurred.

      format: date-time

    - `organization_id: optional string or null`

      Organization ID this activity is associated with

    - `organization_uuid: optional string or null`

      Organization UUID where the activity occurred. Null when the activity is not tied to an organization (for example, login and logout events or calls to the Compliance API).

  - `OrgJoinRequestInstantApproved object`

    Join request was instantly approved.

    - `type: optional "org_join_request_instant_approved"`

      default: org_join_request_instant_approved

    - `actor: APIActor or UserActor or UnauthenticatedUserActor or 9 more`

      - `APIActor object`

        - `type: optional "api_actor"`

          default: api_actor

        - `api_key_id: string`

        - `ip_address: string`

        - `user_agent: string`

      - `UserActor object`

        - `type: optional "user_actor"`

          default: user_actor

        - `email_address: string`

          format: email

        - `ip_address: string`

        - `user_agent: string`

        - `user_id: string`

      - `UnauthenticatedUserActor object`

        - `type: optional "unauthenticated_user_actor"`

          default: unauthenticated_user_actor

        - `ip_address: string`

        - `user_agent: string`

        - `unauthenticated_email_address: optional string or null`

          format: email

      - `AnthropicActor object`

        - `type: optional "anthropic_actor"`

          default: anthropic_actor

        - `email_address: optional string or null`

          format: email

      - `SystemActor object`

        Automated background processing performed by Anthropic systems, acting
        without a user or customer credential.

        - `type: optional "system_actor"`

          default: system_actor

        - `service: optional string or null`

          Name of the automated process that performed the action, when known.

      - `AgentActor object`

        An agent acting under its own identity rather than a user's.

        - `type: optional "agent_actor"`

          default: agent_actor

        - `agent_id: string`

          The agent's ID, such as "cagt_01HX...".

      - `AdminAPIKeyActor object`

        - `type: optional "admin_api_key_actor"`

          default: admin_api_key_actor

        - `admin_api_key_id: string`

        - `ip_address: string`

        - `user_agent: string`

      - `ServiceAccountActor object`

        - `type: optional "service_account_actor"`

          default: service_account_actor

        - `ip_address: string`

        - `service_account_id: string`

        - `user_agent: string`

      - `ScimDirectorySyncActor object`

        - `type: optional "scim_directory_sync_actor"`

          default: scim_directory_sync_actor

        - `directory_id: string`

        - `workos_event_id: string`

        - `idp_connection_type: optional string or null`

      - `FederatedIdentityActor object`

        A federated external workload authenticated via a verified OIDC token.

        Carries the verified issuer, subject, and audience claims from the
        presented JWT.

        - `type: optional "federated_identity_actor"`

          default: federated_identity_actor

        - `issuer: string`

        - `subject: string`

        - `audience: optional array of string`

        - `ip_address: optional string or null`

        - `user_agent: optional string or null`

      - `FederatedActor object`

        An external identity asserted by a trusted provider — a cloud-provider
        gateway or a customer-registered federation issuer — acting without an
        Anthropic-provisioned account or service account.

        - `type: optional "federated_actor"`

          default: federated_actor

        - `provider: Aws or Azure or Gcp or Oidc`

          - `Aws object`

            Asserting party: the AWS account the organization is bound to.

            - `type: optional "aws"`

              default: aws

            - `account_id: string`

            - `signed_principal: string`

              The AWS-signed ARN of the IAM principal that requested the token.

          - `Azure object`

            Asserting party: the Azure subscription the organization is bound to.

            - `type: optional "azure"`

              default: azure

            - `subscription_id: string`

          - `Gcp object`

            Asserting party: the GCP project the organization is bound to.

            - `type: optional "gcp"`

              default: gcp

            - `project_number: string`

          - `Oidc object`

            Asserting party: a customer-registered OIDC federation issuer.

            - `type: optional "oidc"`

              default: oidc

            - `issuer: optional string or null`

              The federation issuer's URL. Null when the presented credential failed verification.

        - `ip_address: optional string or null`

        - `subject: optional string or null`

          The provider's verified identifier for the caller; its form depends on the provider.

        - `user_agent: optional string or null`

      - `AttestedDeviceActor object`

        An attested mobile device authenticated via Apple App Attest.

        - `type: optional "attested_device_actor"`

          default: attested_device_actor

        - `external_client_id: string`

        - `kid_hash: string`

        - `ip_address: optional string or null`

        - `user_agent: optional string or null`

    - `id: optional string`

      Unique identifier for the activity e.g. 'activity_abcd1234'

    - `created_at: optional string`

      When this activity occurred.

      format: date-time

    - `organization_id: optional string or null`

      Organization ID this activity is associated with

    - `organization_uuid: optional string or null`

      Organization UUID where the activity occurred. Null when the activity is not tied to an organization (for example, login and logout events or calls to the Compliance API).

  - `OrgJoinRequestsBulkDismissed object`

    Admin bulk-dismissed join requests.

    - `type: optional "org_join_requests_bulk_dismissed"`

      default: org_join_requests_bulk_dismissed

    - `actor: APIActor or UserActor or UnauthenticatedUserActor or 9 more`

      - `APIActor object`

        - `type: optional "api_actor"`

          default: api_actor

        - `api_key_id: string`

        - `ip_address: string`

        - `user_agent: string`

      - `UserActor object`

        - `type: optional "user_actor"`

          default: user_actor

        - `email_address: string`

          format: email

        - `ip_address: string`

        - `user_agent: string`

        - `user_id: string`

      - `UnauthenticatedUserActor object`

        - `type: optional "unauthenticated_user_actor"`

          default: unauthenticated_user_actor

        - `ip_address: string`

        - `user_agent: string`

        - `unauthenticated_email_address: optional string or null`

          format: email

      - `AnthropicActor object`

        - `type: optional "anthropic_actor"`

          default: anthropic_actor

        - `email_address: optional string or null`

          format: email

      - `SystemActor object`

        Automated background processing performed by Anthropic systems, acting
        without a user or customer credential.

        - `type: optional "system_actor"`

          default: system_actor

        - `service: optional string or null`

          Name of the automated process that performed the action, when known.

      - `AgentActor object`

        An agent acting under its own identity rather than a user's.

        - `type: optional "agent_actor"`

          default: agent_actor

        - `agent_id: string`

          The agent's ID, such as "cagt_01HX...".

      - `AdminAPIKeyActor object`

        - `type: optional "admin_api_key_actor"`

          default: admin_api_key_actor

        - `admin_api_key_id: string`

        - `ip_address: string`

        - `user_agent: string`

      - `ServiceAccountActor object`

        - `type: optional "service_account_actor"`

          default: service_account_actor

        - `ip_address: string`

        - `service_account_id: string`

        - `user_agent: string`

      - `ScimDirectorySyncActor object`

        - `type: optional "scim_directory_sync_actor"`

          default: scim_directory_sync_actor

        - `directory_id: string`

        - `workos_event_id: string`

        - `idp_connection_type: optional string or null`

      - `FederatedIdentityActor object`

        A federated external workload authenticated via a verified OIDC token.

        Carries the verified issuer, subject, and audience claims from the
        presented JWT.

        - `type: optional "federated_identity_actor"`

          default: federated_identity_actor

        - `issuer: string`

        - `subject: string`

        - `audience: optional array of string`

        - `ip_address: optional string or null`

        - `user_agent: optional string or null`

      - `FederatedActor object`

        An external identity asserted by a trusted provider — a cloud-provider
        gateway or a customer-registered federation issuer — acting without an
        Anthropic-provisioned account or service account.

        - `type: optional "federated_actor"`

          default: federated_actor

        - `provider: Aws or Azure or Gcp or Oidc`

          - `Aws object`

            Asserting party: the AWS account the organization is bound to.

            - `type: optional "aws"`

              default: aws

            - `account_id: string`

            - `signed_principal: string`

              The AWS-signed ARN of the IAM principal that requested the token.

          - `Azure object`

            Asserting party: the Azure subscription the organization is bound to.

            - `type: optional "azure"`

              default: azure

            - `subscription_id: string`

          - `Gcp object`

            Asserting party: the GCP project the organization is bound to.

            - `type: optional "gcp"`

              default: gcp

            - `project_number: string`

          - `Oidc object`

            Asserting party: a customer-registered OIDC federation issuer.

            - `type: optional "oidc"`

              default: oidc

            - `issuer: optional string or null`

              The federation issuer's URL. Null when the presented credential failed verification.

        - `ip_address: optional string or null`

        - `subject: optional string or null`

          The provider's verified identifier for the caller; its form depends on the provider.

        - `user_agent: optional string or null`

      - `AttestedDeviceActor object`

        An attested mobile device authenticated via Apple App Attest.

        - `type: optional "attested_device_actor"`

          default: attested_device_actor

        - `external_client_id: string`

        - `kid_hash: string`

        - `ip_address: optional string or null`

        - `user_agent: optional string or null`

    - `id: optional string`

      Unique identifier for the activity e.g. 'activity_abcd1234'

    - `created_at: optional string`

      When this activity occurred.

      format: date-time

    - `organization_id: optional string or null`

      Organization ID this activity is associated with

    - `organization_uuid: optional string or null`

      Organization UUID where the activity occurred. Null when the activity is not tied to an organization (for example, login and logout events or calls to the Compliance API).

  - `OrgLibrarySubmissionCreated object`

    A member submitted one of their own skills or plugins for publication into the organization library.

    - `type: optional "org_library_submission_created"`

      default: org_library_submission_created

    - `actor: APIActor or UserActor or UnauthenticatedUserActor or 9 more`

      - `APIActor object`

        - `type: optional "api_actor"`

          default: api_actor

        - `api_key_id: string`

        - `ip_address: string`

        - `user_agent: string`

      - `UserActor object`

        - `type: optional "user_actor"`

          default: user_actor

        - `email_address: string`

          format: email

        - `ip_address: string`

        - `user_agent: string`

        - `user_id: string`

      - `UnauthenticatedUserActor object`

        - `type: optional "unauthenticated_user_actor"`

          default: unauthenticated_user_actor

        - `ip_address: string`

        - `user_agent: string`

        - `unauthenticated_email_address: optional string or null`

          format: email

      - `AnthropicActor object`

        - `type: optional "anthropic_actor"`

          default: anthropic_actor

        - `email_address: optional string or null`

          format: email

      - `SystemActor object`

        Automated background processing performed by Anthropic systems, acting
        without a user or customer credential.

        - `type: optional "system_actor"`

          default: system_actor

        - `service: optional string or null`

          Name of the automated process that performed the action, when known.

      - `AgentActor object`

        An agent acting under its own identity rather than a user's.

        - `type: optional "agent_actor"`

          default: agent_actor

        - `agent_id: string`

          The agent's ID, such as "cagt_01HX...".

      - `AdminAPIKeyActor object`

        - `type: optional "admin_api_key_actor"`

          default: admin_api_key_actor

        - `admin_api_key_id: string`

        - `ip_address: string`

        - `user_agent: string`

      - `ServiceAccountActor object`

        - `type: optional "service_account_actor"`

          default: service_account_actor

        - `ip_address: string`

        - `service_account_id: string`

        - `user_agent: string`

      - `ScimDirectorySyncActor object`

        - `type: optional "scim_directory_sync_actor"`

          default: scim_directory_sync_actor

        - `directory_id: string`

        - `workos_event_id: string`

        - `idp_connection_type: optional string or null`

      - `FederatedIdentityActor object`

        A federated external workload authenticated via a verified OIDC token.

        Carries the verified issuer, subject, and audience claims from the
        presented JWT.

        - `type: optional "federated_identity_actor"`

          default: federated_identity_actor

        - `issuer: string`

        - `subject: string`

        - `audience: optional array of string`

        - `ip_address: optional string or null`

        - `user_agent: optional string or null`

      - `FederatedActor object`

        An external identity asserted by a trusted provider — a cloud-provider
        gateway or a customer-registered federation issuer — acting without an
        Anthropic-provisioned account or service account.

        - `type: optional "federated_actor"`

          default: federated_actor

        - `provider: Aws or Azure or Gcp or Oidc`

          - `Aws object`

            Asserting party: the AWS account the organization is bound to.

            - `type: optional "aws"`

              default: aws

            - `account_id: string`

            - `signed_principal: string`

              The AWS-signed ARN of the IAM principal that requested the token.

          - `Azure object`

            Asserting party: the Azure subscription the organization is bound to.

            - `type: optional "azure"`

              default: azure

            - `subscription_id: string`

          - `Gcp object`

            Asserting party: the GCP project the organization is bound to.

            - `type: optional "gcp"`

              default: gcp

            - `project_number: string`

          - `Oidc object`

            Asserting party: a customer-registered OIDC federation issuer.

            - `type: optional "oidc"`

              default: oidc

            - `issuer: optional string or null`

              The federation issuer's URL. Null when the presented credential failed verification.

        - `ip_address: optional string or null`

        - `subject: optional string or null`

          The provider's verified identifier for the caller; its form depends on the provider.

        - `user_agent: optional string or null`

      - `AttestedDeviceActor object`

        An attested mobile device authenticated via Apple App Attest.

        - `type: optional "attested_device_actor"`

          default: attested_device_actor

        - `external_client_id: string`

        - `kid_hash: string`

        - `ip_address: optional string or null`

        - `user_agent: optional string or null`

    - `library_submission_id: string`

      The submission.

    - `publish_policy: "off" or "open" or "review" or "unspecified"`

      The organization's Publishing setting when the submission was made: "review" (Requires review) or "open" (Open). Any decision, and whether a reviewer made it, is recorded as org_library_submission_resolved with the same library_submission_id.

      - `"off"`

      - `"open"`

      - `"review"`

      - `"unspecified"`

    - `source_kind: "plugin" or "skill" or "unspecified"`

      Whether the item was submitted as a skill or as a plugin.

      - `"plugin"`

      - `"skill"`

      - `"unspecified"`

    - `source_plugin_id: string`

      The member's own skill or plugin that was submitted.

    - `source_plugin_version_id: string`

      The exact version that was submitted.

    - `id: optional string`

      Unique identifier for the activity e.g. 'activity_abcd1234'

    - `created_at: optional string`

      When this activity occurred.

      format: date-time

    - `organization_id: optional string or null`

      Organization ID this activity is associated with

    - `organization_uuid: optional string or null`

      Organization UUID where the activity occurred. Null when the activity is not tied to an organization (for example, login and logout events or calls to the Compliance API).

    - `updates_published_plugin_id: optional string or null`

      The existing library entry this submission proposes to update; unset for a new entry.

  - `OrgLibrarySubmissionResolved object`

    A member's submission of a skill or plugin to the organization library was accepted or denied, or an accepted one finished publishing.

    - `type: optional "org_library_submission_resolved"`

      default: org_library_submission_resolved

    - `actor: APIActor or UserActor or UnauthenticatedUserActor or 9 more`

      - `APIActor object`

        - `type: optional "api_actor"`

          default: api_actor

        - `api_key_id: string`

        - `ip_address: string`

        - `user_agent: string`

      - `UserActor object`

        - `type: optional "user_actor"`

          default: user_actor

        - `email_address: string`

          format: email

        - `ip_address: string`

        - `user_agent: string`

        - `user_id: string`

      - `UnauthenticatedUserActor object`

        - `type: optional "unauthenticated_user_actor"`

          default: unauthenticated_user_actor

        - `ip_address: string`

        - `user_agent: string`

        - `unauthenticated_email_address: optional string or null`

          format: email

      - `AnthropicActor object`

        - `type: optional "anthropic_actor"`

          default: anthropic_actor

        - `email_address: optional string or null`

          format: email

      - `SystemActor object`

        Automated background processing performed by Anthropic systems, acting
        without a user or customer credential.

        - `type: optional "system_actor"`

          default: system_actor

        - `service: optional string or null`

          Name of the automated process that performed the action, when known.

      - `AgentActor object`

        An agent acting under its own identity rather than a user's.

        - `type: optional "agent_actor"`

          default: agent_actor

        - `agent_id: string`

          The agent's ID, such as "cagt_01HX...".

      - `AdminAPIKeyActor object`

        - `type: optional "admin_api_key_actor"`

          default: admin_api_key_actor

        - `admin_api_key_id: string`

        - `ip_address: string`

        - `user_agent: string`

      - `ServiceAccountActor object`

        - `type: optional "service_account_actor"`

          default: service_account_actor

        - `ip_address: string`

        - `service_account_id: string`

        - `user_agent: string`

      - `ScimDirectorySyncActor object`

        - `type: optional "scim_directory_sync_actor"`

          default: scim_directory_sync_actor

        - `directory_id: string`

        - `workos_event_id: string`

        - `idp_connection_type: optional string or null`

      - `FederatedIdentityActor object`

        A federated external workload authenticated via a verified OIDC token.

        Carries the verified issuer, subject, and audience claims from the
        presented JWT.

        - `type: optional "federated_identity_actor"`

          default: federated_identity_actor

        - `issuer: string`

        - `subject: string`

        - `audience: optional array of string`

        - `ip_address: optional string or null`

        - `user_agent: optional string or null`

      - `FederatedActor object`

        An external identity asserted by a trusted provider — a cloud-provider
        gateway or a customer-registered federation issuer — acting without an
        Anthropic-provisioned account or service account.

        - `type: optional "federated_actor"`

          default: federated_actor

        - `provider: Aws or Azure or Gcp or Oidc`

          - `Aws object`

            Asserting party: the AWS account the organization is bound to.

            - `type: optional "aws"`

              default: aws

            - `account_id: string`

            - `signed_principal: string`

              The AWS-signed ARN of the IAM principal that requested the token.

          - `Azure object`

            Asserting party: the Azure subscription the organization is bound to.

            - `type: optional "azure"`

              default: azure

            - `subscription_id: string`

          - `Gcp object`

            Asserting party: the GCP project the organization is bound to.

            - `type: optional "gcp"`

              default: gcp

            - `project_number: string`

          - `Oidc object`

            Asserting party: a customer-registered OIDC federation issuer.

            - `type: optional "oidc"`

              default: oidc

            - `issuer: optional string or null`

              The federation issuer's URL. Null when the presented credential failed verification.

        - `ip_address: optional string or null`

        - `subject: optional string or null`

          The provider's verified identifier for the caller; its form depends on the provider.

        - `user_agent: optional string or null`

      - `AttestedDeviceActor object`

        An attested mobile device authenticated via Apple App Attest.

        - `type: optional "attested_device_actor"`

          default: attested_device_actor

        - `external_client_id: string`

        - `kid_hash: string`

        - `ip_address: optional string or null`

        - `user_agent: optional string or null`

    - `audience: "groups" or "organization" or "unspecified"`

      Who can see the published entry: the whole organization, or only the groups in installation_preference_group_ids. Unspecified on a denial, and on an accepted update to an existing library entry that kept that entry's audience.

      - `"groups"`

      - `"organization"`

      - `"unspecified"`

    - `content_hash: string`

      SHA-256 digest (hex) of the submitted version's archive, as submitted. Set only on a record whose publish_completed is true, and may be empty even there. A digest of the content, never the content itself.

    - `decision: "accepted" or "denied" or "unspecified"`

      Whether the submission was accepted into the library or denied.

      - `"accepted"`

      - `"denied"`

      - `"unspecified"`

    - `destination_marketplace_id: string`

      The marketplace the submission was accepted into. Empty on a denial.

    - `publish_completed: boolean`

      Whether publication had completed when this record was written. If it completed with the acceptance, there is one accepted record and this is true. Otherwise this is false, and if publication completes later, a second accepted record with the same library_submission_id follows with this set to true.

    - `published_plugin_version_id: string`

      The published version. Empty when publish_completed is false.

    - `source_plugin_id: string`

      The member's own skill or plugin that was submitted.

    - `source_plugin_version_id: string`

      The exact version that was decided on.

    - `id: optional string`

      Unique identifier for the activity e.g. 'activity_abcd1234'

    - `attestations: optional array of object`

      Legal attestations given with the decision, such as "safe_for_phi"; empty when none were given, and on a second accepted record.

      - `type: string`

        Attestation type, such as "safe_for_phi" (acceptance of the HIPAA notice shown for the change).

      - `content_hash: string`

        Digest of the legal text that was accepted, identifying its version, as the actor's client reported it (not verified against a known document).

    - `created_at: optional string`

      When this activity occurred.

      format: date-time

    - `installation_preference: optional string or null`

      The installation preference the submission was accepted with: "available", "auto_install" or "required". Unset on a denial, and when an update to an existing library entry was accepted without one.

    - `installation_preference_group_ids: optional array of string`

      The groups chosen to receive the accepted entry at its installation_preference; when audience is "groups" they are the only members who can see it. Empty on a denial and when no groups were chosen.

    - `library_submission_id: optional string or null`

      The submission that was decided on.

    - `organization_id: optional string or null`

      Organization ID this activity is associated with

    - `organization_uuid: optional string or null`

      Organization UUID where the activity occurred. Null when the activity is not tied to an organization (for example, login and logout events or calls to the Compliance API).

    - `publish_policy: optional "off" or "open" or "review" or "unspecified" or null`

      How this submission was resolved, whatever the organization's setting: "review" when a library reviewer accepted or denied it, "open" when it was accepted on submission with no reviewer.

      - `"off"`

      - `"open"`

      - `"review"`

      - `"unspecified"`

    - `reviewed_by_user_id: optional string or null`

      The library reviewer who made the decision; unset when the submission was accepted without review (publish_policy "open"), or if the reviewer's account had been deleted when this record was written.

    - `submitted_by_user_id: optional string or null`

      The member who made the submission.

  - `OrgLibrarySubmissionWithdrawn object`

    A pending submission to the organization library was withdrawn before any reviewer decided on it.

    - `type: optional "org_library_submission_withdrawn"`

      default: org_library_submission_withdrawn

    - `actor: APIActor or UserActor or UnauthenticatedUserActor or 9 more`

      - `APIActor object`

        - `type: optional "api_actor"`

          default: api_actor

        - `api_key_id: string`

        - `ip_address: string`

        - `user_agent: string`

      - `UserActor object`

        - `type: optional "user_actor"`

          default: user_actor

        - `email_address: string`

          format: email

        - `ip_address: string`

        - `user_agent: string`

        - `user_id: string`

      - `UnauthenticatedUserActor object`

        - `type: optional "unauthenticated_user_actor"`

          default: unauthenticated_user_actor

        - `ip_address: string`

        - `user_agent: string`

        - `unauthenticated_email_address: optional string or null`

          format: email

      - `AnthropicActor object`

        - `type: optional "anthropic_actor"`

          default: anthropic_actor

        - `email_address: optional string or null`

          format: email

      - `SystemActor object`

        Automated background processing performed by Anthropic systems, acting
        without a user or customer credential.

        - `type: optional "system_actor"`

          default: system_actor

        - `service: optional string or null`

          Name of the automated process that performed the action, when known.

      - `AgentActor object`

        An agent acting under its own identity rather than a user's.

        - `type: optional "agent_actor"`

          default: agent_actor

        - `agent_id: string`

          The agent's ID, such as "cagt_01HX...".

      - `AdminAPIKeyActor object`

        - `type: optional "admin_api_key_actor"`

          default: admin_api_key_actor

        - `admin_api_key_id: string`

        - `ip_address: string`

        - `user_agent: string`

      - `ServiceAccountActor object`

        - `type: optional "service_account_actor"`

          default: service_account_actor

        - `ip_address: string`

        - `service_account_id: string`

        - `user_agent: string`

      - `ScimDirectorySyncActor object`

        - `type: optional "scim_directory_sync_actor"`

          default: scim_directory_sync_actor

        - `directory_id: string`

        - `workos_event_id: string`

        - `idp_connection_type: optional string or null`

      - `FederatedIdentityActor object`

        A federated external workload authenticated via a verified OIDC token.

        Carries the verified issuer, subject, and audience claims from the
        presented JWT.

        - `type: optional "federated_identity_actor"`

          default: federated_identity_actor

        - `issuer: string`

        - `subject: string`

        - `audience: optional array of string`

        - `ip_address: optional string or null`

        - `user_agent: optional string or null`

      - `FederatedActor object`

        An external identity asserted by a trusted provider — a cloud-provider
        gateway or a customer-registered federation issuer — acting without an
        Anthropic-provisioned account or service account.

        - `type: optional "federated_actor"`

          default: federated_actor

        - `provider: Aws or Azure or Gcp or Oidc`

          - `Aws object`

            Asserting party: the AWS account the organization is bound to.

            - `type: optional "aws"`

              default: aws

            - `account_id: string`

            - `signed_principal: string`

              The AWS-signed ARN of the IAM principal that requested the token.

          - `Azure object`

            Asserting party: the Azure subscription the organization is bound to.

            - `type: optional "azure"`

              default: azure

            - `subscription_id: string`

          - `Gcp object`

            Asserting party: the GCP project the organization is bound to.

            - `type: optional "gcp"`

              default: gcp

            - `project_number: string`

          - `Oidc object`

            Asserting party: a customer-registered OIDC federation issuer.

            - `type: optional "oidc"`

              default: oidc

            - `issuer: optional string or null`

              The federation issuer's URL. Null when the presented credential failed verification.

        - `ip_address: optional string or null`

        - `subject: optional string or null`

          The provider's verified identifier for the caller; its form depends on the provider.

        - `user_agent: optional string or null`

      - `AttestedDeviceActor object`

        An attested mobile device authenticated via Apple App Attest.

        - `type: optional "attested_device_actor"`

          default: attested_device_actor

        - `external_client_id: string`

        - `kid_hash: string`

        - `ip_address: optional string or null`

        - `user_agent: optional string or null`

    - `library_submission_id: string`

      The submission.

    - `reason: "requester" or "source_removed" or "unspecified"`

      Why the submission was withdrawn.

      - `"requester"`

      - `"source_removed"`

      - `"unspecified"`

    - `source_kind: "plugin" or "skill" or "unspecified"`

      Whether the withdrawn item had been submitted as a skill or as a plugin.

      - `"plugin"`

      - `"skill"`

      - `"unspecified"`

    - `source_plugin_id: string`

      The member's own skill or plugin that had been submitted.

    - `source_plugin_version_id: string`

      The version that had been submitted.

    - `id: optional string`

      Unique identifier for the activity e.g. 'activity_abcd1234'

    - `created_at: optional string`

      When this activity occurred.

      format: date-time

    - `organization_id: optional string or null`

      Organization ID this activity is associated with

    - `organization_uuid: optional string or null`

      Organization UUID where the activity occurred. Null when the activity is not tied to an organization (for example, login and logout events or calls to the Compliance API).

  - `OrgMagicLinkSecondFactorToggled object`

    Organization magic link second factor was toggled.

    - `type: optional "org_magic_link_second_factor_toggled"`

      default: org_magic_link_second_factor_toggled

    - `actor: APIActor or UserActor or UnauthenticatedUserActor or 9 more`

      - `APIActor object`

        - `type: optional "api_actor"`

          default: api_actor

        - `api_key_id: string`

        - `ip_address: string`

        - `user_agent: string`

      - `UserActor object`

        - `type: optional "user_actor"`

          default: user_actor

        - `email_address: string`

          format: email

        - `ip_address: string`

        - `user_agent: string`

        - `user_id: string`

      - `UnauthenticatedUserActor object`

        - `type: optional "unauthenticated_user_actor"`

          default: unauthenticated_user_actor

        - `ip_address: string`

        - `user_agent: string`

        - `unauthenticated_email_address: optional string or null`

          format: email

      - `AnthropicActor object`

        - `type: optional "anthropic_actor"`

          default: anthropic_actor

        - `email_address: optional string or null`

          format: email

      - `SystemActor object`

        Automated background processing performed by Anthropic systems, acting
        without a user or customer credential.

        - `type: optional "system_actor"`

          default: system_actor

        - `service: optional string or null`

          Name of the automated process that performed the action, when known.

      - `AgentActor object`

        An agent acting under its own identity rather than a user's.

        - `type: optional "agent_actor"`

          default: agent_actor

        - `agent_id: string`

          The agent's ID, such as "cagt_01HX...".

      - `AdminAPIKeyActor object`

        - `type: optional "admin_api_key_actor"`

          default: admin_api_key_actor

        - `admin_api_key_id: string`

        - `ip_address: string`

        - `user_agent: string`

      - `ServiceAccountActor object`

        - `type: optional "service_account_actor"`

          default: service_account_actor

        - `ip_address: string`

        - `service_account_id: string`

        - `user_agent: string`

      - `ScimDirectorySyncActor object`

        - `type: optional "scim_directory_sync_actor"`

          default: scim_directory_sync_actor

        - `directory_id: string`

        - `workos_event_id: string`

        - `idp_connection_type: optional string or null`

      - `FederatedIdentityActor object`

        A federated external workload authenticated via a verified OIDC token.

        Carries the verified issuer, subject, and audience claims from the
        presented JWT.

        - `type: optional "federated_identity_actor"`

          default: federated_identity_actor

        - `issuer: string`

        - `subject: string`

        - `audience: optional array of string`

        - `ip_address: optional string or null`

        - `user_agent: optional string or null`

      - `FederatedActor object`

        An external identity asserted by a trusted provider — a cloud-provider
        gateway or a customer-registered federation issuer — acting without an
        Anthropic-provisioned account or service account.

        - `type: optional "federated_actor"`

          default: federated_actor

        - `provider: Aws or Azure or Gcp or Oidc`

          - `Aws object`

            Asserting party: the AWS account the organization is bound to.

            - `type: optional "aws"`

              default: aws

            - `account_id: string`

            - `signed_principal: string`

              The AWS-signed ARN of the IAM principal that requested the token.

          - `Azure object`

            Asserting party: the Azure subscription the organization is bound to.

            - `type: optional "azure"`

              default: azure

            - `subscription_id: string`

          - `Gcp object`

            Asserting party: the GCP project the organization is bound to.

            - `type: optional "gcp"`

              default: gcp

            - `project_number: string`

          - `Oidc object`

            Asserting party: a customer-registered OIDC federation issuer.

            - `type: optional "oidc"`

              default: oidc

            - `issuer: optional string or null`

              The federation issuer's URL. Null when the presented credential failed verification.

        - `ip_address: optional string or null`

        - `subject: optional string or null`

          The provider's verified identifier for the caller; its form depends on the provider.

        - `user_agent: optional string or null`

      - `AttestedDeviceActor object`

        An attested mobile device authenticated via Apple App Attest.

        - `type: optional "attested_device_actor"`

          default: attested_device_actor

        - `external_client_id: string`

        - `kid_hash: string`

        - `ip_address: optional string or null`

        - `user_agent: optional string or null`

    - `enabled: boolean`

      Whether members signing in with SSO must also complete a magic link as a second factor, after this change.

    - `id: optional string`

      Unique identifier for the activity e.g. 'activity_abcd1234'

    - `created_at: optional string`

      When this activity occurred.

      format: date-time

    - `organization_id: optional string or null`

      Organization ID this activity is associated with

    - `organization_uuid: optional string or null`

      Organization UUID where the activity occurred. Null when the activity is not tied to an organization (for example, login and logout events or calls to the Compliance API).

  - `OrgMemberAvatarRemoved object`

    An administrator removed another member's profile picture.

    - `type: optional "org_member_avatar_removed"`

      default: org_member_avatar_removed

    - `actor: APIActor or UserActor or UnauthenticatedUserActor or 9 more`

      - `APIActor object`

        - `type: optional "api_actor"`

          default: api_actor

        - `api_key_id: string`

        - `ip_address: string`

        - `user_agent: string`

      - `UserActor object`

        - `type: optional "user_actor"`

          default: user_actor

        - `email_address: string`

          format: email

        - `ip_address: string`

        - `user_agent: string`

        - `user_id: string`

      - `UnauthenticatedUserActor object`

        - `type: optional "unauthenticated_user_actor"`

          default: unauthenticated_user_actor

        - `ip_address: string`

        - `user_agent: string`

        - `unauthenticated_email_address: optional string or null`

          format: email

      - `AnthropicActor object`

        - `type: optional "anthropic_actor"`

          default: anthropic_actor

        - `email_address: optional string or null`

          format: email

      - `SystemActor object`

        Automated background processing performed by Anthropic systems, acting
        without a user or customer credential.

        - `type: optional "system_actor"`

          default: system_actor

        - `service: optional string or null`

          Name of the automated process that performed the action, when known.

      - `AgentActor object`

        An agent acting under its own identity rather than a user's.

        - `type: optional "agent_actor"`

          default: agent_actor

        - `agent_id: string`

          The agent's ID, such as "cagt_01HX...".

      - `AdminAPIKeyActor object`

        - `type: optional "admin_api_key_actor"`

          default: admin_api_key_actor

        - `admin_api_key_id: string`

        - `ip_address: string`

        - `user_agent: string`

      - `ServiceAccountActor object`

        - `type: optional "service_account_actor"`

          default: service_account_actor

        - `ip_address: string`

        - `service_account_id: string`

        - `user_agent: string`

      - `ScimDirectorySyncActor object`

        - `type: optional "scim_directory_sync_actor"`

          default: scim_directory_sync_actor

        - `directory_id: string`

        - `workos_event_id: string`

        - `idp_connection_type: optional string or null`

      - `FederatedIdentityActor object`

        A federated external workload authenticated via a verified OIDC token.

        Carries the verified issuer, subject, and audience claims from the
        presented JWT.

        - `type: optional "federated_identity_actor"`

          default: federated_identity_actor

        - `issuer: string`

        - `subject: string`

        - `audience: optional array of string`

        - `ip_address: optional string or null`

        - `user_agent: optional string or null`

      - `FederatedActor object`

        An external identity asserted by a trusted provider — a cloud-provider
        gateway or a customer-registered federation issuer — acting without an
        Anthropic-provisioned account or service account.

        - `type: optional "federated_actor"`

          default: federated_actor

        - `provider: Aws or Azure or Gcp or Oidc`

          - `Aws object`

            Asserting party: the AWS account the organization is bound to.

            - `type: optional "aws"`

              default: aws

            - `account_id: string`

            - `signed_principal: string`

              The AWS-signed ARN of the IAM principal that requested the token.

          - `Azure object`

            Asserting party: the Azure subscription the organization is bound to.

            - `type: optional "azure"`

              default: azure

            - `subscription_id: string`

          - `Gcp object`

            Asserting party: the GCP project the organization is bound to.

            - `type: optional "gcp"`

              default: gcp

            - `project_number: string`

          - `Oidc object`

            Asserting party: a customer-registered OIDC federation issuer.

            - `type: optional "oidc"`

              default: oidc

            - `issuer: optional string or null`

              The federation issuer's URL. Null when the presented credential failed verification.

        - `ip_address: optional string or null`

        - `subject: optional string or null`

          The provider's verified identifier for the caller; its form depends on the provider.

        - `user_agent: optional string or null`

      - `AttestedDeviceActor object`

        An attested mobile device authenticated via Apple App Attest.

        - `type: optional "attested_device_actor"`

          default: attested_device_actor

        - `external_client_id: string`

        - `kid_hash: string`

        - `ip_address: optional string or null`

        - `user_agent: optional string or null`

    - `user_id: string`

      Tagged ID of the member whose profile picture was removed.

    - `id: optional string`

      Unique identifier for the activity e.g. 'activity_abcd1234'

    - `created_at: optional string`

      When this activity occurred.

      format: date-time

    - `organization_id: optional string or null`

      Organization ID this activity is associated with

    - `organization_uuid: optional string or null`

      Organization UUID where the activity occurred. Null when the activity is not tied to an organization (for example, login and logout events or calls to the Compliance API).

  - `OrgMemberInvitesDisabled object`

    Admin disabled member invites for the organization.

    - `type: optional "org_member_invites_disabled"`

      default: org_member_invites_disabled

    - `actor: APIActor or UserActor or UnauthenticatedUserActor or 9 more`

      - `APIActor object`

        - `type: optional "api_actor"`

          default: api_actor

        - `api_key_id: string`

        - `ip_address: string`

        - `user_agent: string`

      - `UserActor object`

        - `type: optional "user_actor"`

          default: user_actor

        - `email_address: string`

          format: email

        - `ip_address: string`

        - `user_agent: string`

        - `user_id: string`

      - `UnauthenticatedUserActor object`

        - `type: optional "unauthenticated_user_actor"`

          default: unauthenticated_user_actor

        - `ip_address: string`

        - `user_agent: string`

        - `unauthenticated_email_address: optional string or null`

          format: email

      - `AnthropicActor object`

        - `type: optional "anthropic_actor"`

          default: anthropic_actor

        - `email_address: optional string or null`

          format: email

      - `SystemActor object`

        Automated background processing performed by Anthropic systems, acting
        without a user or customer credential.

        - `type: optional "system_actor"`

          default: system_actor

        - `service: optional string or null`

          Name of the automated process that performed the action, when known.

      - `AgentActor object`

        An agent acting under its own identity rather than a user's.

        - `type: optional "agent_actor"`

          default: agent_actor

        - `agent_id: string`

          The agent's ID, such as "cagt_01HX...".

      - `AdminAPIKeyActor object`

        - `type: optional "admin_api_key_actor"`

          default: admin_api_key_actor

        - `admin_api_key_id: string`

        - `ip_address: string`

        - `user_agent: string`

      - `ServiceAccountActor object`

        - `type: optional "service_account_actor"`

          default: service_account_actor

        - `ip_address: string`

        - `service_account_id: string`

        - `user_agent: string`

      - `ScimDirectorySyncActor object`

        - `type: optional "scim_directory_sync_actor"`

          default: scim_directory_sync_actor

        - `directory_id: string`

        - `workos_event_id: string`

        - `idp_connection_type: optional string or null`

      - `FederatedIdentityActor object`

        A federated external workload authenticated via a verified OIDC token.

        Carries the verified issuer, subject, and audience claims from the
        presented JWT.

        - `type: optional "federated_identity_actor"`

          default: federated_identity_actor

        - `issuer: string`

        - `subject: string`

        - `audience: optional array of string`

        - `ip_address: optional string or null`

        - `user_agent: optional string or null`

      - `FederatedActor object`

        An external identity asserted by a trusted provider — a cloud-provider
        gateway or a customer-registered federation issuer — acting without an
        Anthropic-provisioned account or service account.

        - `type: optional "federated_actor"`

          default: federated_actor

        - `provider: Aws or Azure or Gcp or Oidc`

          - `Aws object`

            Asserting party: the AWS account the organization is bound to.

            - `type: optional "aws"`

              default: aws

            - `account_id: string`

            - `signed_principal: string`

              The AWS-signed ARN of the IAM principal that requested the token.

          - `Azure object`

            Asserting party: the Azure subscription the organization is bound to.

            - `type: optional "azure"`

              default: azure

            - `subscription_id: string`

          - `Gcp object`

            Asserting party: the GCP project the organization is bound to.

            - `type: optional "gcp"`

              default: gcp

            - `project_number: string`

          - `Oidc object`

            Asserting party: a customer-registered OIDC federation issuer.

            - `type: optional "oidc"`

              default: oidc

            - `issuer: optional string or null`

              The federation issuer's URL. Null when the presented credential failed verification.

        - `ip_address: optional string or null`

        - `subject: optional string or null`

          The provider's verified identifier for the caller; its form depends on the provider.

        - `user_agent: optional string or null`

      - `AttestedDeviceActor object`

        An attested mobile device authenticated via Apple App Attest.

        - `type: optional "attested_device_actor"`

          default: attested_device_actor

        - `external_client_id: string`

        - `kid_hash: string`

        - `ip_address: optional string or null`

        - `user_agent: optional string or null`

    - `id: optional string`

      Unique identifier for the activity e.g. 'activity_abcd1234'

    - `created_at: optional string`

      When this activity occurred.

      format: date-time

    - `organization_id: optional string or null`

      Organization ID this activity is associated with

    - `organization_uuid: optional string or null`

      Organization UUID where the activity occurred. Null when the activity is not tied to an organization (for example, login and logout events or calls to the Compliance API).

  - `OrgMemberInvitesEnabled object`

    Admin enabled member invites for the organization.

    - `type: optional "org_member_invites_enabled"`

      default: org_member_invites_enabled

    - `actor: APIActor or UserActor or UnauthenticatedUserActor or 9 more`

      - `APIActor object`

        - `type: optional "api_actor"`

          default: api_actor

        - `api_key_id: string`

        - `ip_address: string`

        - `user_agent: string`

      - `UserActor object`

        - `type: optional "user_actor"`

          default: user_actor

        - `email_address: string`

          format: email

        - `ip_address: string`

        - `user_agent: string`

        - `user_id: string`

      - `UnauthenticatedUserActor object`

        - `type: optional "unauthenticated_user_actor"`

          default: unauthenticated_user_actor

        - `ip_address: string`

        - `user_agent: string`

        - `unauthenticated_email_address: optional string or null`

          format: email

      - `AnthropicActor object`

        - `type: optional "anthropic_actor"`

          default: anthropic_actor

        - `email_address: optional string or null`

          format: email

      - `SystemActor object`

        Automated background processing performed by Anthropic systems, acting
        without a user or customer credential.

        - `type: optional "system_actor"`

          default: system_actor

        - `service: optional string or null`

          Name of the automated process that performed the action, when known.

      - `AgentActor object`

        An agent acting under its own identity rather than a user's.

        - `type: optional "agent_actor"`

          default: agent_actor

        - `agent_id: string`

          The agent's ID, such as "cagt_01HX...".

      - `AdminAPIKeyActor object`

        - `type: optional "admin_api_key_actor"`

          default: admin_api_key_actor

        - `admin_api_key_id: string`

        - `ip_address: string`

        - `user_agent: string`

      - `ServiceAccountActor object`

        - `type: optional "service_account_actor"`

          default: service_account_actor

        - `ip_address: string`

        - `service_account_id: string`

        - `user_agent: string`

      - `ScimDirectorySyncActor object`

        - `type: optional "scim_directory_sync_actor"`

          default: scim_directory_sync_actor

        - `directory_id: string`

        - `workos_event_id: string`

        - `idp_connection_type: optional string or null`

      - `FederatedIdentityActor object`

        A federated external workload authenticated via a verified OIDC token.

        Carries the verified issuer, subject, and audience claims from the
        presented JWT.

        - `type: optional "federated_identity_actor"`

          default: federated_identity_actor

        - `issuer: string`

        - `subject: string`

        - `audience: optional array of string`

        - `ip_address: optional string or null`

        - `user_agent: optional string or null`

      - `FederatedActor object`

        An external identity asserted by a trusted provider — a cloud-provider
        gateway or a customer-registered federation issuer — acting without an
        Anthropic-provisioned account or service account.

        - `type: optional "federated_actor"`

          default: federated_actor

        - `provider: Aws or Azure or Gcp or Oidc`

          - `Aws object`

            Asserting party: the AWS account the organization is bound to.

            - `type: optional "aws"`

              default: aws

            - `account_id: string`

            - `signed_principal: string`

              The AWS-signed ARN of the IAM principal that requested the token.

          - `Azure object`

            Asserting party: the Azure subscription the organization is bound to.

            - `type: optional "azure"`

              default: azure

            - `subscription_id: string`

          - `Gcp object`

            Asserting party: the GCP project the organization is bound to.

            - `type: optional "gcp"`

              default: gcp

            - `project_number: string`

          - `Oidc object`

            Asserting party: a customer-registered OIDC federation issuer.

            - `type: optional "oidc"`

              default: oidc

            - `issuer: optional string or null`

              The federation issuer's URL. Null when the presented credential failed verification.

        - `ip_address: optional string or null`

        - `subject: optional string or null`

          The provider's verified identifier for the caller; its form depends on the provider.

        - `user_agent: optional string or null`

      - `AttestedDeviceActor object`

        An attested mobile device authenticated via Apple App Attest.

        - `type: optional "attested_device_actor"`

          default: attested_device_actor

        - `external_client_id: string`

        - `kid_hash: string`

        - `ip_address: optional string or null`

        - `user_agent: optional string or null`

    - `id: optional string`

      Unique identifier for the activity e.g. 'activity_abcd1234'

    - `created_at: optional string`

      When this activity occurred.

      format: date-time

    - `organization_id: optional string or null`

      Organization ID this activity is associated with

    - `organization_uuid: optional string or null`

      Organization UUID where the activity occurred. Null when the activity is not tied to an organization (for example, login and logout events or calls to the Compliance API).

  - `OrgMembersExported object`

    Organization members list was exported as CSV.

    - `type: optional "org_members_exported"`

      default: org_members_exported

    - `actor: APIActor or UserActor or UnauthenticatedUserActor or 9 more`

      - `APIActor object`

        - `type: optional "api_actor"`

          default: api_actor

        - `api_key_id: string`

        - `ip_address: string`

        - `user_agent: string`

      - `UserActor object`

        - `type: optional "user_actor"`

          default: user_actor

        - `email_address: string`

          format: email

        - `ip_address: string`

        - `user_agent: string`

        - `user_id: string`

      - `UnauthenticatedUserActor object`

        - `type: optional "unauthenticated_user_actor"`

          default: unauthenticated_user_actor

        - `ip_address: string`

        - `user_agent: string`

        - `unauthenticated_email_address: optional string or null`

          format: email

      - `AnthropicActor object`

        - `type: optional "anthropic_actor"`

          default: anthropic_actor

        - `email_address: optional string or null`

          format: email

      - `SystemActor object`

        Automated background processing performed by Anthropic systems, acting
        without a user or customer credential.

        - `type: optional "system_actor"`

          default: system_actor

        - `service: optional string or null`

          Name of the automated process that performed the action, when known.

      - `AgentActor object`

        An agent acting under its own identity rather than a user's.

        - `type: optional "agent_actor"`

          default: agent_actor

        - `agent_id: string`

          The agent's ID, such as "cagt_01HX...".

      - `AdminAPIKeyActor object`

        - `type: optional "admin_api_key_actor"`

          default: admin_api_key_actor

        - `admin_api_key_id: string`

        - `ip_address: string`

        - `user_agent: string`

      - `ServiceAccountActor object`

        - `type: optional "service_account_actor"`

          default: service_account_actor

        - `ip_address: string`

        - `service_account_id: string`

        - `user_agent: string`

      - `ScimDirectorySyncActor object`

        - `type: optional "scim_directory_sync_actor"`

          default: scim_directory_sync_actor

        - `directory_id: string`

        - `workos_event_id: string`

        - `idp_connection_type: optional string or null`

      - `FederatedIdentityActor object`

        A federated external workload authenticated via a verified OIDC token.

        Carries the verified issuer, subject, and audience claims from the
        presented JWT.

        - `type: optional "federated_identity_actor"`

          default: federated_identity_actor

        - `issuer: string`

        - `subject: string`

        - `audience: optional array of string`

        - `ip_address: optional string or null`

        - `user_agent: optional string or null`

      - `FederatedActor object`

        An external identity asserted by a trusted provider — a cloud-provider
        gateway or a customer-registered federation issuer — acting without an
        Anthropic-provisioned account or service account.

        - `type: optional "federated_actor"`

          default: federated_actor

        - `provider: Aws or Azure or Gcp or Oidc`

          - `Aws object`

            Asserting party: the AWS account the organization is bound to.

            - `type: optional "aws"`

              default: aws

            - `account_id: string`

            - `signed_principal: string`

              The AWS-signed ARN of the IAM principal that requested the token.

          - `Azure object`

            Asserting party: the Azure subscription the organization is bound to.

            - `type: optional "azure"`

              default: azure

            - `subscription_id: string`

          - `Gcp object`

            Asserting party: the GCP project the organization is bound to.

            - `type: optional "gcp"`

              default: gcp

            - `project_number: string`

          - `Oidc object`

            Asserting party: a customer-registered OIDC federation issuer.

            - `type: optional "oidc"`

              default: oidc

            - `issuer: optional string or null`

              The federation issuer's URL. Null when the presented credential failed verification.

        - `ip_address: optional string or null`

        - `subject: optional string or null`

          The provider's verified identifier for the caller; its form depends on the provider.

        - `user_agent: optional string or null`

      - `AttestedDeviceActor object`

        An attested mobile device authenticated via Apple App Attest.

        - `type: optional "attested_device_actor"`

          default: attested_device_actor

        - `external_client_id: string`

        - `kid_hash: string`

        - `ip_address: optional string or null`

        - `user_agent: optional string or null`

    - `id: optional string`

      Unique identifier for the activity e.g. 'activity_abcd1234'

    - `created_at: optional string`

      When this activity occurred.

      format: date-time

    - `organization_id: optional string or null`

      Organization ID this activity is associated with

    - `organization_uuid: optional string or null`

      Organization UUID where the activity occurred. Null when the activity is not tied to an organization (for example, login and logout events or calls to the Compliance API).

  - `OrgModelDefaultUpdated object`

    An organization or role default model setting was changed by an administrator.

    - `type: optional "org_model_default_updated"`

      default: org_model_default_updated

    - `action: "cleared" or "set" or "unspecified"`

      Whether the default model was set or cleared

      - `"cleared"`

      - `"set"`

      - `"unspecified"`

    - `actor: APIActor or UserActor or UnauthenticatedUserActor or 9 more`

      - `APIActor object`

        - `type: optional "api_actor"`

          default: api_actor

        - `api_key_id: string`

        - `ip_address: string`

        - `user_agent: string`

      - `UserActor object`

        - `type: optional "user_actor"`

          default: user_actor

        - `email_address: string`

          format: email

        - `ip_address: string`

        - `user_agent: string`

        - `user_id: string`

      - `UnauthenticatedUserActor object`

        - `type: optional "unauthenticated_user_actor"`

          default: unauthenticated_user_actor

        - `ip_address: string`

        - `user_agent: string`

        - `unauthenticated_email_address: optional string or null`

          format: email

      - `AnthropicActor object`

        - `type: optional "anthropic_actor"`

          default: anthropic_actor

        - `email_address: optional string or null`

          format: email

      - `SystemActor object`

        Automated background processing performed by Anthropic systems, acting
        without a user or customer credential.

        - `type: optional "system_actor"`

          default: system_actor

        - `service: optional string or null`

          Name of the automated process that performed the action, when known.

      - `AgentActor object`

        An agent acting under its own identity rather than a user's.

        - `type: optional "agent_actor"`

          default: agent_actor

        - `agent_id: string`

          The agent's ID, such as "cagt_01HX...".

      - `AdminAPIKeyActor object`

        - `type: optional "admin_api_key_actor"`

          default: admin_api_key_actor

        - `admin_api_key_id: string`

        - `ip_address: string`

        - `user_agent: string`

      - `ServiceAccountActor object`

        - `type: optional "service_account_actor"`

          default: service_account_actor

        - `ip_address: string`

        - `service_account_id: string`

        - `user_agent: string`

      - `ScimDirectorySyncActor object`

        - `type: optional "scim_directory_sync_actor"`

          default: scim_directory_sync_actor

        - `directory_id: string`

        - `workos_event_id: string`

        - `idp_connection_type: optional string or null`

      - `FederatedIdentityActor object`

        A federated external workload authenticated via a verified OIDC token.

        Carries the verified issuer, subject, and audience claims from the
        presented JWT.

        - `type: optional "federated_identity_actor"`

          default: federated_identity_actor

        - `issuer: string`

        - `subject: string`

        - `audience: optional array of string`

        - `ip_address: optional string or null`

        - `user_agent: optional string or null`

      - `FederatedActor object`

        An external identity asserted by a trusted provider — a cloud-provider
        gateway or a customer-registered federation issuer — acting without an
        Anthropic-provisioned account or service account.

        - `type: optional "federated_actor"`

          default: federated_actor

        - `provider: Aws or Azure or Gcp or Oidc`

          - `Aws object`

            Asserting party: the AWS account the organization is bound to.

            - `type: optional "aws"`

              default: aws

            - `account_id: string`

            - `signed_principal: string`

              The AWS-signed ARN of the IAM principal that requested the token.

          - `Azure object`

            Asserting party: the Azure subscription the organization is bound to.

            - `type: optional "azure"`

              default: azure

            - `subscription_id: string`

          - `Gcp object`

            Asserting party: the GCP project the organization is bound to.

            - `type: optional "gcp"`

              default: gcp

            - `project_number: string`

          - `Oidc object`

            Asserting party: a customer-registered OIDC federation issuer.

            - `type: optional "oidc"`

              default: oidc

            - `issuer: optional string or null`

              The federation issuer's URL. Null when the presented credential failed verification.

        - `ip_address: optional string or null`

        - `subject: optional string or null`

          The provider's verified identifier for the caller; its form depends on the provider.

        - `user_agent: optional string or null`

      - `AttestedDeviceActor object`

        An attested mobile device authenticated via Apple App Attest.

        - `type: optional "attested_device_actor"`

          default: attested_device_actor

        - `external_client_id: string`

        - `kid_hash: string`

        - `ip_address: optional string or null`

        - `user_agent: optional string or null`

    - `override_user_selection: boolean`

      Whether the default is enforced as a fixed default, resetting members' own model selections at the start of each new conversation

    - `principal_id: string`

      Tagged ID of the organization or role the default applies to

    - `principal_type: "org" or "rbac_role" or "unspecified"`

      Whether the default applies to the whole organization or to a single role

      - `"org"`

      - `"rbac_role"`

      - `"unspecified"`

    - `id: optional string`

      Unique identifier for the activity e.g. 'activity_abcd1234'

    - `created_at: optional string`

      When this activity occurred.

      format: date-time

    - `default_model: optional string or null`

      The model set as the default, when the action is set

    - `model_access: optional array of object`

      The per-model access overrides set for this principal; absent when no overrides are configured

      - `api_name: string`

        The model the decision applies to

      - `enabled: boolean`

        Whether members with this principal may select the model

      - `max_effort_level: optional string or null`

        The highest effort level members may select for this model, when capped

    - `organization_id: optional string or null`

      Organization ID this activity is associated with

    - `organization_uuid: optional string or null`

      Organization UUID where the activity occurred. Null when the activity is not tied to an organization (for example, login and logout events or calls to the Compliance API).

  - `OrgModelLowAgenticModeUpdated object`

    An administrator turned efficient mode for unified Chat and Cowork on or off for an organization or a role.

    - `type: optional "org_model_low_agentic_mode_updated"`

      default: org_model_low_agentic_mode_updated

    - `actor: APIActor or UserActor or UnauthenticatedUserActor or 9 more`

      - `APIActor object`

        - `type: optional "api_actor"`

          default: api_actor

        - `api_key_id: string`

        - `ip_address: string`

        - `user_agent: string`

      - `UserActor object`

        - `type: optional "user_actor"`

          default: user_actor

        - `email_address: string`

          format: email

        - `ip_address: string`

        - `user_agent: string`

        - `user_id: string`

      - `UnauthenticatedUserActor object`

        - `type: optional "unauthenticated_user_actor"`

          default: unauthenticated_user_actor

        - `ip_address: string`

        - `user_agent: string`

        - `unauthenticated_email_address: optional string or null`

          format: email

      - `AnthropicActor object`

        - `type: optional "anthropic_actor"`

          default: anthropic_actor

        - `email_address: optional string or null`

          format: email

      - `SystemActor object`

        Automated background processing performed by Anthropic systems, acting
        without a user or customer credential.

        - `type: optional "system_actor"`

          default: system_actor

        - `service: optional string or null`

          Name of the automated process that performed the action, when known.

      - `AgentActor object`

        An agent acting under its own identity rather than a user's.

        - `type: optional "agent_actor"`

          default: agent_actor

        - `agent_id: string`

          The agent's ID, such as "cagt_01HX...".

      - `AdminAPIKeyActor object`

        - `type: optional "admin_api_key_actor"`

          default: admin_api_key_actor

        - `admin_api_key_id: string`

        - `ip_address: string`

        - `user_agent: string`

      - `ServiceAccountActor object`

        - `type: optional "service_account_actor"`

          default: service_account_actor

        - `ip_address: string`

        - `service_account_id: string`

        - `user_agent: string`

      - `ScimDirectorySyncActor object`

        - `type: optional "scim_directory_sync_actor"`

          default: scim_directory_sync_actor

        - `directory_id: string`

        - `workos_event_id: string`

        - `idp_connection_type: optional string or null`

      - `FederatedIdentityActor object`

        A federated external workload authenticated via a verified OIDC token.

        Carries the verified issuer, subject, and audience claims from the
        presented JWT.

        - `type: optional "federated_identity_actor"`

          default: federated_identity_actor

        - `issuer: string`

        - `subject: string`

        - `audience: optional array of string`

        - `ip_address: optional string or null`

        - `user_agent: optional string or null`

      - `FederatedActor object`

        An external identity asserted by a trusted provider — a cloud-provider
        gateway or a customer-registered federation issuer — acting without an
        Anthropic-provisioned account or service account.

        - `type: optional "federated_actor"`

          default: federated_actor

        - `provider: Aws or Azure or Gcp or Oidc`

          - `Aws object`

            Asserting party: the AWS account the organization is bound to.

            - `type: optional "aws"`

              default: aws

            - `account_id: string`

            - `signed_principal: string`

              The AWS-signed ARN of the IAM principal that requested the token.

          - `Azure object`

            Asserting party: the Azure subscription the organization is bound to.

            - `type: optional "azure"`

              default: azure

            - `subscription_id: string`

          - `Gcp object`

            Asserting party: the GCP project the organization is bound to.

            - `type: optional "gcp"`

              default: gcp

            - `project_number: string`

          - `Oidc object`

            Asserting party: a customer-registered OIDC federation issuer.

            - `type: optional "oidc"`

              default: oidc

            - `issuer: optional string or null`

              The federation issuer's URL. Null when the presented credential failed verification.

        - `ip_address: optional string or null`

        - `subject: optional string or null`

          The provider's verified identifier for the caller; its form depends on the provider.

        - `user_agent: optional string or null`

      - `AttestedDeviceActor object`

        An attested mobile device authenticated via Apple App Attest.

        - `type: optional "attested_device_actor"`

          default: attested_device_actor

        - `external_client_id: string`

        - `kid_hash: string`

        - `ip_address: optional string or null`

        - `user_agent: optional string or null`

    - `enabled: boolean`

      Whether efficient mode for unified Chat and Cowork is now turned on for the organization or role

    - `principal_id: string`

      Tagged ID of the organization or role the change applies to

    - `principal_type: "org" or "rbac_role" or "unspecified"`

      Whether the change applies to the whole organization or to a single role

      - `"org"`

      - `"rbac_role"`

      - `"unspecified"`

    - `id: optional string`

      Unique identifier for the activity e.g. 'activity_abcd1234'

    - `created_at: optional string`

      When this activity occurred.

      format: date-time

    - `organization_id: optional string or null`

      Organization ID this activity is associated with

    - `organization_uuid: optional string or null`

      Organization UUID where the activity occurred. Null when the activity is not tied to an organization (for example, login and logout events or calls to the Compliance API).

  - `OrgModelRouterUpdated object`

    An administrator turned the model router for unified Chat and Cowork on or off for an organization or a role.

    - `type: optional "org_model_router_updated"`

      default: org_model_router_updated

    - `actor: APIActor or UserActor or UnauthenticatedUserActor or 9 more`

      - `APIActor object`

        - `type: optional "api_actor"`

          default: api_actor

        - `api_key_id: string`

        - `ip_address: string`

        - `user_agent: string`

      - `UserActor object`

        - `type: optional "user_actor"`

          default: user_actor

        - `email_address: string`

          format: email

        - `ip_address: string`

        - `user_agent: string`

        - `user_id: string`

      - `UnauthenticatedUserActor object`

        - `type: optional "unauthenticated_user_actor"`

          default: unauthenticated_user_actor

        - `ip_address: string`

        - `user_agent: string`

        - `unauthenticated_email_address: optional string or null`

          format: email

      - `AnthropicActor object`

        - `type: optional "anthropic_actor"`

          default: anthropic_actor

        - `email_address: optional string or null`

          format: email

      - `SystemActor object`

        Automated background processing performed by Anthropic systems, acting
        without a user or customer credential.

        - `type: optional "system_actor"`

          default: system_actor

        - `service: optional string or null`

          Name of the automated process that performed the action, when known.

      - `AgentActor object`

        An agent acting under its own identity rather than a user's.

        - `type: optional "agent_actor"`

          default: agent_actor

        - `agent_id: string`

          The agent's ID, such as "cagt_01HX...".

      - `AdminAPIKeyActor object`

        - `type: optional "admin_api_key_actor"`

          default: admin_api_key_actor

        - `admin_api_key_id: string`

        - `ip_address: string`

        - `user_agent: string`

      - `ServiceAccountActor object`

        - `type: optional "service_account_actor"`

          default: service_account_actor

        - `ip_address: string`

        - `service_account_id: string`

        - `user_agent: string`

      - `ScimDirectorySyncActor object`

        - `type: optional "scim_directory_sync_actor"`

          default: scim_directory_sync_actor

        - `directory_id: string`

        - `workos_event_id: string`

        - `idp_connection_type: optional string or null`

      - `FederatedIdentityActor object`

        A federated external workload authenticated via a verified OIDC token.

        Carries the verified issuer, subject, and audience claims from the
        presented JWT.

        - `type: optional "federated_identity_actor"`

          default: federated_identity_actor

        - `issuer: string`

        - `subject: string`

        - `audience: optional array of string`

        - `ip_address: optional string or null`

        - `user_agent: optional string or null`

      - `FederatedActor object`

        An external identity asserted by a trusted provider — a cloud-provider
        gateway or a customer-registered federation issuer — acting without an
        Anthropic-provisioned account or service account.

        - `type: optional "federated_actor"`

          default: federated_actor

        - `provider: Aws or Azure or Gcp or Oidc`

          - `Aws object`

            Asserting party: the AWS account the organization is bound to.

            - `type: optional "aws"`

              default: aws

            - `account_id: string`

            - `signed_principal: string`

              The AWS-signed ARN of the IAM principal that requested the token.

          - `Azure object`

            Asserting party: the Azure subscription the organization is bound to.

            - `type: optional "azure"`

              default: azure

            - `subscription_id: string`

          - `Gcp object`

            Asserting party: the GCP project the organization is bound to.

            - `type: optional "gcp"`

              default: gcp

            - `project_number: string`

          - `Oidc object`

            Asserting party: a customer-registered OIDC federation issuer.

            - `type: optional "oidc"`

              default: oidc

            - `issuer: optional string or null`

              The federation issuer's URL. Null when the presented credential failed verification.

        - `ip_address: optional string or null`

        - `subject: optional string or null`

          The provider's verified identifier for the caller; its form depends on the provider.

        - `user_agent: optional string or null`

      - `AttestedDeviceActor object`

        An attested mobile device authenticated via Apple App Attest.

        - `type: optional "attested_device_actor"`

          default: attested_device_actor

        - `external_client_id: string`

        - `kid_hash: string`

        - `ip_address: optional string or null`

        - `user_agent: optional string or null`

    - `enabled: boolean`

      Whether the model router for unified Chat and Cowork is now turned on for the organization or role

    - `principal_id: string`

      Tagged ID of the organization or role the change applies to

    - `principal_type: "org" or "rbac_role" or "unspecified"`

      Whether the change applies to the whole organization or to a single role

      - `"org"`

      - `"rbac_role"`

      - `"unspecified"`

    - `id: optional string`

      Unique identifier for the activity e.g. 'activity_abcd1234'

    - `created_at: optional string`

      When this activity occurred.

      format: date-time

    - `enabled_for_admins: optional boolean or null`

      Whether the model router is now selected for the built-in Admin role. When it is selected, `enabled` is false. Null if this update did not change that selection.

    - `enabled_for_owners: optional boolean or null`

      Whether the model router is now selected for the built-in Owner and Primary Owner roles. When it is selected, `enabled` is false. Null if this update did not change that selection.

    - `organization_id: optional string or null`

      Organization ID this activity is associated with

    - `organization_uuid: optional string or null`

      Organization UUID where the activity occurred. Null when the activity is not tied to an organization (for example, login and logout events or calls to the Compliance API).

  - `OrgOfficeAgentsOtlpSettingsUpdated object`

    The organization's Office agents OpenTelemetry monitoring export settings were updated.

    - `type: optional "org_office_agents_otlp_settings_updated"`

      default: org_office_agents_otlp_settings_updated

    - `actor: APIActor or UserActor or UnauthenticatedUserActor or 9 more`

      - `APIActor object`

        - `type: optional "api_actor"`

          default: api_actor

        - `api_key_id: string`

        - `ip_address: string`

        - `user_agent: string`

      - `UserActor object`

        - `type: optional "user_actor"`

          default: user_actor

        - `email_address: string`

          format: email

        - `ip_address: string`

        - `user_agent: string`

        - `user_id: string`

      - `UnauthenticatedUserActor object`

        - `type: optional "unauthenticated_user_actor"`

          default: unauthenticated_user_actor

        - `ip_address: string`

        - `user_agent: string`

        - `unauthenticated_email_address: optional string or null`

          format: email

      - `AnthropicActor object`

        - `type: optional "anthropic_actor"`

          default: anthropic_actor

        - `email_address: optional string or null`

          format: email

      - `SystemActor object`

        Automated background processing performed by Anthropic systems, acting
        without a user or customer credential.

        - `type: optional "system_actor"`

          default: system_actor

        - `service: optional string or null`

          Name of the automated process that performed the action, when known.

      - `AgentActor object`

        An agent acting under its own identity rather than a user's.

        - `type: optional "agent_actor"`

          default: agent_actor

        - `agent_id: string`

          The agent's ID, such as "cagt_01HX...".

      - `AdminAPIKeyActor object`

        - `type: optional "admin_api_key_actor"`

          default: admin_api_key_actor

        - `admin_api_key_id: string`

        - `ip_address: string`

        - `user_agent: string`

      - `ServiceAccountActor object`

        - `type: optional "service_account_actor"`

          default: service_account_actor

        - `ip_address: string`

        - `service_account_id: string`

        - `user_agent: string`

      - `ScimDirectorySyncActor object`

        - `type: optional "scim_directory_sync_actor"`

          default: scim_directory_sync_actor

        - `directory_id: string`

        - `workos_event_id: string`

        - `idp_connection_type: optional string or null`

      - `FederatedIdentityActor object`

        A federated external workload authenticated via a verified OIDC token.

        Carries the verified issuer, subject, and audience claims from the
        presented JWT.

        - `type: optional "federated_identity_actor"`

          default: federated_identity_actor

        - `issuer: string`

        - `subject: string`

        - `audience: optional array of string`

        - `ip_address: optional string or null`

        - `user_agent: optional string or null`

      - `FederatedActor object`

        An external identity asserted by a trusted provider — a cloud-provider
        gateway or a customer-registered federation issuer — acting without an
        Anthropic-provisioned account or service account.

        - `type: optional "federated_actor"`

          default: federated_actor

        - `provider: Aws or Azure or Gcp or Oidc`

          - `Aws object`

            Asserting party: the AWS account the organization is bound to.

            - `type: optional "aws"`

              default: aws

            - `account_id: string`

            - `signed_principal: string`

              The AWS-signed ARN of the IAM principal that requested the token.

          - `Azure object`

            Asserting party: the Azure subscription the organization is bound to.

            - `type: optional "azure"`

              default: azure

            - `subscription_id: string`

          - `Gcp object`

            Asserting party: the GCP project the organization is bound to.

            - `type: optional "gcp"`

              default: gcp

            - `project_number: string`

          - `Oidc object`

            Asserting party: a customer-registered OIDC federation issuer.

            - `type: optional "oidc"`

              default: oidc

            - `issuer: optional string or null`

              The federation issuer's URL. Null when the presented credential failed verification.

        - `ip_address: optional string or null`

        - `subject: optional string or null`

          The provider's verified identifier for the caller; its form depends on the provider.

        - `user_agent: optional string or null`

      - `AttestedDeviceActor object`

        An attested mobile device authenticated via Apple App Attest.

        - `type: optional "attested_device_actor"`

          default: attested_device_actor

        - `external_client_id: string`

        - `kid_hash: string`

        - `ip_address: optional string or null`

        - `user_agent: optional string or null`

    - `id: optional string`

      Unique identifier for the activity e.g. 'activity_abcd1234'

    - `created_at: optional string`

      When this activity occurred.

      format: date-time

    - `new_otlp_protocol: optional string or null`

      The OpenTelemetry export protocol after the change. Null if the protocol is unset or was not itself modified by this update.

    - `organization_id: optional string or null`

      Organization ID this activity is associated with

    - `organization_uuid: optional string or null`

      Organization UUID where the activity occurred. Null when the activity is not tied to an organization (for example, login and logout events or calls to the Compliance API).

    - `otlp_endpoint_change: optional "changed" or "cleared" or "set" or "unspecified" or null`

      Whether the OpenTelemetry export endpoint was set, changed, or cleared. 'set' is recorded when an endpoint is saved where there was none, 'changed' when a saved endpoint is replaced by a different value, and 'cleared' when a saved endpoint is removed. Null if this update did not modify the endpoint. The endpoint itself is never included.

      - `"changed"`

      - `"cleared"`

      - `"set"`

      - `"unspecified"`

    - `otlp_headers_change: optional "cleared" or "set" or "unspecified" or null`

      Whether the OpenTelemetry export headers were set or cleared. 'set' is recorded for any non-empty submission, including resubmission of an unchanged value. Header values are never included. Null if this update did not set or clear the headers.

      - `"cleared"`

      - `"set"`

      - `"unspecified"`

    - `previous_otlp_protocol: optional string or null`

      The OpenTelemetry export protocol before the change. Null if the protocol was previously unset or was not itself modified by this update.

  - `OrgParentJoinProposalCreated object`

    Organization parent join proposal was created.

    - `type: optional "org_parent_join_proposal_created"`

      default: org_parent_join_proposal_created

    - `actor: APIActor or UserActor or UnauthenticatedUserActor or 9 more`

      - `APIActor object`

        - `type: optional "api_actor"`

          default: api_actor

        - `api_key_id: string`

        - `ip_address: string`

        - `user_agent: string`

      - `UserActor object`

        - `type: optional "user_actor"`

          default: user_actor

        - `email_address: string`

          format: email

        - `ip_address: string`

        - `user_agent: string`

        - `user_id: string`

      - `UnauthenticatedUserActor object`

        - `type: optional "unauthenticated_user_actor"`

          default: unauthenticated_user_actor

        - `ip_address: string`

        - `user_agent: string`

        - `unauthenticated_email_address: optional string or null`

          format: email

      - `AnthropicActor object`

        - `type: optional "anthropic_actor"`

          default: anthropic_actor

        - `email_address: optional string or null`

          format: email

      - `SystemActor object`

        Automated background processing performed by Anthropic systems, acting
        without a user or customer credential.

        - `type: optional "system_actor"`

          default: system_actor

        - `service: optional string or null`

          Name of the automated process that performed the action, when known.

      - `AgentActor object`

        An agent acting under its own identity rather than a user's.

        - `type: optional "agent_actor"`

          default: agent_actor

        - `agent_id: string`

          The agent's ID, such as "cagt_01HX...".

      - `AdminAPIKeyActor object`

        - `type: optional "admin_api_key_actor"`

          default: admin_api_key_actor

        - `admin_api_key_id: string`

        - `ip_address: string`

        - `user_agent: string`

      - `ServiceAccountActor object`

        - `type: optional "service_account_actor"`

          default: service_account_actor

        - `ip_address: string`

        - `service_account_id: string`

        - `user_agent: string`

      - `ScimDirectorySyncActor object`

        - `type: optional "scim_directory_sync_actor"`

          default: scim_directory_sync_actor

        - `directory_id: string`

        - `workos_event_id: string`

        - `idp_connection_type: optional string or null`

      - `FederatedIdentityActor object`

        A federated external workload authenticated via a verified OIDC token.

        Carries the verified issuer, subject, and audience claims from the
        presented JWT.

        - `type: optional "federated_identity_actor"`

          default: federated_identity_actor

        - `issuer: string`

        - `subject: string`

        - `audience: optional array of string`

        - `ip_address: optional string or null`

        - `user_agent: optional string or null`

      - `FederatedActor object`

        An external identity asserted by a trusted provider — a cloud-provider
        gateway or a customer-registered federation issuer — acting without an
        Anthropic-provisioned account or service account.

        - `type: optional "federated_actor"`

          default: federated_actor

        - `provider: Aws or Azure or Gcp or Oidc`

          - `Aws object`

            Asserting party: the AWS account the organization is bound to.

            - `type: optional "aws"`

              default: aws

            - `account_id: string`

            - `signed_principal: string`

              The AWS-signed ARN of the IAM principal that requested the token.

          - `Azure object`

            Asserting party: the Azure subscription the organization is bound to.

            - `type: optional "azure"`

              default: azure

            - `subscription_id: string`

          - `Gcp object`

            Asserting party: the GCP project the organization is bound to.

            - `type: optional "gcp"`

              default: gcp

            - `project_number: string`

          - `Oidc object`

            Asserting party: a customer-registered OIDC federation issuer.

            - `type: optional "oidc"`

              default: oidc

            - `issuer: optional string or null`

              The federation issuer's URL. Null when the presented credential failed verification.

        - `ip_address: optional string or null`

        - `subject: optional string or null`

          The provider's verified identifier for the caller; its form depends on the provider.

        - `user_agent: optional string or null`

      - `AttestedDeviceActor object`

        An attested mobile device authenticated via Apple App Attest.

        - `type: optional "attested_device_actor"`

          default: attested_device_actor

        - `external_client_id: string`

        - `kid_hash: string`

        - `ip_address: optional string or null`

        - `user_agent: optional string or null`

    - `id: optional string`

      Unique identifier for the activity e.g. 'activity_abcd1234'

    - `created_at: optional string`

      When this activity occurred.

      format: date-time

    - `incoming_organization_uuid: optional string or null`

      The UUID of the organization proposed to join the parent organization. Not set on events recorded before this field existed.

    - `organization_id: optional string or null`

      Organization ID this activity is associated with

    - `organization_uuid: optional string or null`

      Organization UUID where the activity occurred. Null when the activity is not tied to an organization (for example, login and logout events or calls to the Compliance API).

    - `incoming_organization_id: optional string or null`

      **Deprecated**

      The organization proposed to join the parent organization, e.g. "org_01HX...". Not set on events recorded before this field existed. Deprecated: use incoming_organization_uuid instead.

  - `OrgParentSearchPerformed object`

    Organization parent search was performed.

    - `type: optional "org_parent_search_performed"`

      default: org_parent_search_performed

    - `actor: APIActor or UserActor or UnauthenticatedUserActor or 9 more`

      - `APIActor object`

        - `type: optional "api_actor"`

          default: api_actor

        - `api_key_id: string`

        - `ip_address: string`

        - `user_agent: string`

      - `UserActor object`

        - `type: optional "user_actor"`

          default: user_actor

        - `email_address: string`

          format: email

        - `ip_address: string`

        - `user_agent: string`

        - `user_id: string`

      - `UnauthenticatedUserActor object`

        - `type: optional "unauthenticated_user_actor"`

          default: unauthenticated_user_actor

        - `ip_address: string`

        - `user_agent: string`

        - `unauthenticated_email_address: optional string or null`

          format: email

      - `AnthropicActor object`

        - `type: optional "anthropic_actor"`

          default: anthropic_actor

        - `email_address: optional string or null`

          format: email

      - `SystemActor object`

        Automated background processing performed by Anthropic systems, acting
        without a user or customer credential.

        - `type: optional "system_actor"`

          default: system_actor

        - `service: optional string or null`

          Name of the automated process that performed the action, when known.

      - `AgentActor object`

        An agent acting under its own identity rather than a user's.

        - `type: optional "agent_actor"`

          default: agent_actor

        - `agent_id: string`

          The agent's ID, such as "cagt_01HX...".

      - `AdminAPIKeyActor object`

        - `type: optional "admin_api_key_actor"`

          default: admin_api_key_actor

        - `admin_api_key_id: string`

        - `ip_address: string`

        - `user_agent: string`

      - `ServiceAccountActor object`

        - `type: optional "service_account_actor"`

          default: service_account_actor

        - `ip_address: string`

        - `service_account_id: string`

        - `user_agent: string`

      - `ScimDirectorySyncActor object`

        - `type: optional "scim_directory_sync_actor"`

          default: scim_directory_sync_actor

        - `directory_id: string`

        - `workos_event_id: string`

        - `idp_connection_type: optional string or null`

      - `FederatedIdentityActor object`

        A federated external workload authenticated via a verified OIDC token.

        Carries the verified issuer, subject, and audience claims from the
        presented JWT.

        - `type: optional "federated_identity_actor"`

          default: federated_identity_actor

        - `issuer: string`

        - `subject: string`

        - `audience: optional array of string`

        - `ip_address: optional string or null`

        - `user_agent: optional string or null`

      - `FederatedActor object`

        An external identity asserted by a trusted provider — a cloud-provider
        gateway or a customer-registered federation issuer — acting without an
        Anthropic-provisioned account or service account.

        - `type: optional "federated_actor"`

          default: federated_actor

        - `provider: Aws or Azure or Gcp or Oidc`

          - `Aws object`

            Asserting party: the AWS account the organization is bound to.

            - `type: optional "aws"`

              default: aws

            - `account_id: string`

            - `signed_principal: string`

              The AWS-signed ARN of the IAM principal that requested the token.

          - `Azure object`

            Asserting party: the Azure subscription the organization is bound to.

            - `type: optional "azure"`

              default: azure

            - `subscription_id: string`

          - `Gcp object`

            Asserting party: the GCP project the organization is bound to.

            - `type: optional "gcp"`

              default: gcp

            - `project_number: string`

          - `Oidc object`

            Asserting party: a customer-registered OIDC federation issuer.

            - `type: optional "oidc"`

              default: oidc

            - `issuer: optional string or null`

              The federation issuer's URL. Null when the presented credential failed verification.

        - `ip_address: optional string or null`

        - `subject: optional string or null`

          The provider's verified identifier for the caller; its form depends on the provider.

        - `user_agent: optional string or null`

      - `AttestedDeviceActor object`

        An attested mobile device authenticated via Apple App Attest.

        - `type: optional "attested_device_actor"`

          default: attested_device_actor

        - `external_client_id: string`

        - `kid_hash: string`

        - `ip_address: optional string or null`

        - `user_agent: optional string or null`

    - `id: optional string`

      Unique identifier for the activity e.g. 'activity_abcd1234'

    - `created_at: optional string`

      When this activity occurred.

      format: date-time

    - `organization_id: optional string or null`

      Organization ID this activity is associated with

    - `organization_uuid: optional string or null`

      Organization UUID where the activity occurred. Null when the activity is not tied to an organization (for example, login and logout events or calls to the Compliance API).

  - `OrgProductDataDeletionRequested object`

    Deletion of a product's data for all members of the organization was requested.

    - `type: optional "org_product_data_deletion_requested"`

      default: org_product_data_deletion_requested

    - `actor: APIActor or UserActor or UnauthenticatedUserActor or 9 more`

      - `APIActor object`

        - `type: optional "api_actor"`

          default: api_actor

        - `api_key_id: string`

        - `ip_address: string`

        - `user_agent: string`

      - `UserActor object`

        - `type: optional "user_actor"`

          default: user_actor

        - `email_address: string`

          format: email

        - `ip_address: string`

        - `user_agent: string`

        - `user_id: string`

      - `UnauthenticatedUserActor object`

        - `type: optional "unauthenticated_user_actor"`

          default: unauthenticated_user_actor

        - `ip_address: string`

        - `user_agent: string`

        - `unauthenticated_email_address: optional string or null`

          format: email

      - `AnthropicActor object`

        - `type: optional "anthropic_actor"`

          default: anthropic_actor

        - `email_address: optional string or null`

          format: email

      - `SystemActor object`

        Automated background processing performed by Anthropic systems, acting
        without a user or customer credential.

        - `type: optional "system_actor"`

          default: system_actor

        - `service: optional string or null`

          Name of the automated process that performed the action, when known.

      - `AgentActor object`

        An agent acting under its own identity rather than a user's.

        - `type: optional "agent_actor"`

          default: agent_actor

        - `agent_id: string`

          The agent's ID, such as "cagt_01HX...".

      - `AdminAPIKeyActor object`

        - `type: optional "admin_api_key_actor"`

          default: admin_api_key_actor

        - `admin_api_key_id: string`

        - `ip_address: string`

        - `user_agent: string`

      - `ServiceAccountActor object`

        - `type: optional "service_account_actor"`

          default: service_account_actor

        - `ip_address: string`

        - `service_account_id: string`

        - `user_agent: string`

      - `ScimDirectorySyncActor object`

        - `type: optional "scim_directory_sync_actor"`

          default: scim_directory_sync_actor

        - `directory_id: string`

        - `workos_event_id: string`

        - `idp_connection_type: optional string or null`

      - `FederatedIdentityActor object`

        A federated external workload authenticated via a verified OIDC token.

        Carries the verified issuer, subject, and audience claims from the
        presented JWT.

        - `type: optional "federated_identity_actor"`

          default: federated_identity_actor

        - `issuer: string`

        - `subject: string`

        - `audience: optional array of string`

        - `ip_address: optional string or null`

        - `user_agent: optional string or null`

      - `FederatedActor object`

        An external identity asserted by a trusted provider — a cloud-provider
        gateway or a customer-registered federation issuer — acting without an
        Anthropic-provisioned account or service account.

        - `type: optional "federated_actor"`

          default: federated_actor

        - `provider: Aws or Azure or Gcp or Oidc`

          - `Aws object`

            Asserting party: the AWS account the organization is bound to.

            - `type: optional "aws"`

              default: aws

            - `account_id: string`

            - `signed_principal: string`

              The AWS-signed ARN of the IAM principal that requested the token.

          - `Azure object`

            Asserting party: the Azure subscription the organization is bound to.

            - `type: optional "azure"`

              default: azure

            - `subscription_id: string`

          - `Gcp object`

            Asserting party: the GCP project the organization is bound to.

            - `type: optional "gcp"`

              default: gcp

            - `project_number: string`

          - `Oidc object`

            Asserting party: a customer-registered OIDC federation issuer.

            - `type: optional "oidc"`

              default: oidc

            - `issuer: optional string or null`

              The federation issuer's URL. Null when the presented credential failed verification.

        - `ip_address: optional string or null`

        - `subject: optional string or null`

          The provider's verified identifier for the caller; its form depends on the provider.

        - `user_agent: optional string or null`

      - `AttestedDeviceActor object`

        An attested mobile device authenticated via Apple App Attest.

        - `type: optional "attested_device_actor"`

          default: attested_device_actor

        - `external_client_id: string`

        - `kid_hash: string`

        - `ip_address: optional string or null`

        - `user_agent: optional string or null`

    - `product: "claude_duet" or "unspecified"`

      The product whose data is to be deleted.

      - `"claude_duet"`

      - `"unspecified"`

    - `id: optional string`

      Unique identifier for the activity e.g. 'activity_abcd1234'

    - `created_at: optional string`

      When this activity occurred.

      format: date-time

    - `organization_id: optional string or null`

      Organization ID this activity is associated with

    - `organization_uuid: optional string or null`

      Organization UUID where the activity occurred. Null when the activity is not tied to an organization (for example, login and logout events or calls to the Compliance API).

  - `OrgPurviewSensitivityLabelUpdated object`

    A Microsoft Purview sensitivity label was added to or removed from the organization's list of blocked labels.

    - `type: optional "org_purview_sensitivity_label_updated"`

      default: org_purview_sensitivity_label_updated

    - `action: "blocked" or "unblocked" or "unspecified"`

      "blocked" when the label was added to the organization's list of blocked labels, or "unblocked" when it was removed from it, either on its own or as part of unlinking the tenant.

      - `"blocked"`

      - `"unblocked"`

      - `"unspecified"`

    - `actor: APIActor or UserActor or UnauthenticatedUserActor or 9 more`

      - `APIActor object`

        - `type: optional "api_actor"`

          default: api_actor

        - `api_key_id: string`

        - `ip_address: string`

        - `user_agent: string`

      - `UserActor object`

        - `type: optional "user_actor"`

          default: user_actor

        - `email_address: string`

          format: email

        - `ip_address: string`

        - `user_agent: string`

        - `user_id: string`

      - `UnauthenticatedUserActor object`

        - `type: optional "unauthenticated_user_actor"`

          default: unauthenticated_user_actor

        - `ip_address: string`

        - `user_agent: string`

        - `unauthenticated_email_address: optional string or null`

          format: email

      - `AnthropicActor object`

        - `type: optional "anthropic_actor"`

          default: anthropic_actor

        - `email_address: optional string or null`

          format: email

      - `SystemActor object`

        Automated background processing performed by Anthropic systems, acting
        without a user or customer credential.

        - `type: optional "system_actor"`

          default: system_actor

        - `service: optional string or null`

          Name of the automated process that performed the action, when known.

      - `AgentActor object`

        An agent acting under its own identity rather than a user's.

        - `type: optional "agent_actor"`

          default: agent_actor

        - `agent_id: string`

          The agent's ID, such as "cagt_01HX...".

      - `AdminAPIKeyActor object`

        - `type: optional "admin_api_key_actor"`

          default: admin_api_key_actor

        - `admin_api_key_id: string`

        - `ip_address: string`

        - `user_agent: string`

      - `ServiceAccountActor object`

        - `type: optional "service_account_actor"`

          default: service_account_actor

        - `ip_address: string`

        - `service_account_id: string`

        - `user_agent: string`

      - `ScimDirectorySyncActor object`

        - `type: optional "scim_directory_sync_actor"`

          default: scim_directory_sync_actor

        - `directory_id: string`

        - `workos_event_id: string`

        - `idp_connection_type: optional string or null`

      - `FederatedIdentityActor object`

        A federated external workload authenticated via a verified OIDC token.

        Carries the verified issuer, subject, and audience claims from the
        presented JWT.

        - `type: optional "federated_identity_actor"`

          default: federated_identity_actor

        - `issuer: string`

        - `subject: string`

        - `audience: optional array of string`

        - `ip_address: optional string or null`

        - `user_agent: optional string or null`

      - `FederatedActor object`

        An external identity asserted by a trusted provider — a cloud-provider
        gateway or a customer-registered federation issuer — acting without an
        Anthropic-provisioned account or service account.

        - `type: optional "federated_actor"`

          default: federated_actor

        - `provider: Aws or Azure or Gcp or Oidc`

          - `Aws object`

            Asserting party: the AWS account the organization is bound to.

            - `type: optional "aws"`

              default: aws

            - `account_id: string`

            - `signed_principal: string`

              The AWS-signed ARN of the IAM principal that requested the token.

          - `Azure object`

            Asserting party: the Azure subscription the organization is bound to.

            - `type: optional "azure"`

              default: azure

            - `subscription_id: string`

          - `Gcp object`

            Asserting party: the GCP project the organization is bound to.

            - `type: optional "gcp"`

              default: gcp

            - `project_number: string`

          - `Oidc object`

            Asserting party: a customer-registered OIDC federation issuer.

            - `type: optional "oidc"`

              default: oidc

            - `issuer: optional string or null`

              The federation issuer's URL. Null when the presented credential failed verification.

        - `ip_address: optional string or null`

        - `subject: optional string or null`

          The provider's verified identifier for the caller; its form depends on the provider.

        - `user_agent: optional string or null`

      - `AttestedDeviceActor object`

        An attested mobile device authenticated via Apple App Attest.

        - `type: optional "attested_device_actor"`

          default: attested_device_actor

        - `external_client_id: string`

        - `kid_hash: string`

        - `ip_address: optional string or null`

        - `user_agent: optional string or null`

    - `entra_tenant_id: string`

      Directory (tenant) ID of the Microsoft Entra tenant that the label belongs to.

    - `label_id: string`

      ID of the sensitivity label in Microsoft Purview.

    - `id: optional string`

      Unique identifier for the activity e.g. 'activity_abcd1234'

    - `created_at: optional string`

      When this activity occurred.

      format: date-time

    - `organization_id: optional string or null`

      Organization ID this activity is associated with

    - `organization_uuid: optional string or null`

      Organization UUID where the activity occurred. Null when the activity is not tied to an organization (for example, login and logout events or calls to the Compliance API).

  - `OrgSSOAddInitiated object`

    Organization SSO setup was initiated.

    - `type: optional "org_sso_add_initiated"`

      default: org_sso_add_initiated

    - `actor: APIActor or UserActor or UnauthenticatedUserActor or 9 more`

      - `APIActor object`

        - `type: optional "api_actor"`

          default: api_actor

        - `api_key_id: string`

        - `ip_address: string`

        - `user_agent: string`

      - `UserActor object`

        - `type: optional "user_actor"`

          default: user_actor

        - `email_address: string`

          format: email

        - `ip_address: string`

        - `user_agent: string`

        - `user_id: string`

      - `UnauthenticatedUserActor object`

        - `type: optional "unauthenticated_user_actor"`

          default: unauthenticated_user_actor

        - `ip_address: string`

        - `user_agent: string`

        - `unauthenticated_email_address: optional string or null`

          format: email

      - `AnthropicActor object`

        - `type: optional "anthropic_actor"`

          default: anthropic_actor

        - `email_address: optional string or null`

          format: email

      - `SystemActor object`

        Automated background processing performed by Anthropic systems, acting
        without a user or customer credential.

        - `type: optional "system_actor"`

          default: system_actor

        - `service: optional string or null`

          Name of the automated process that performed the action, when known.

      - `AgentActor object`

        An agent acting under its own identity rather than a user's.

        - `type: optional "agent_actor"`

          default: agent_actor

        - `agent_id: string`

          The agent's ID, such as "cagt_01HX...".

      - `AdminAPIKeyActor object`

        - `type: optional "admin_api_key_actor"`

          default: admin_api_key_actor

        - `admin_api_key_id: string`

        - `ip_address: string`

        - `user_agent: string`

      - `ServiceAccountActor object`

        - `type: optional "service_account_actor"`

          default: service_account_actor

        - `ip_address: string`

        - `service_account_id: string`

        - `user_agent: string`

      - `ScimDirectorySyncActor object`

        - `type: optional "scim_directory_sync_actor"`

          default: scim_directory_sync_actor

        - `directory_id: string`

        - `workos_event_id: string`

        - `idp_connection_type: optional string or null`

      - `FederatedIdentityActor object`

        A federated external workload authenticated via a verified OIDC token.

        Carries the verified issuer, subject, and audience claims from the
        presented JWT.

        - `type: optional "federated_identity_actor"`

          default: federated_identity_actor

        - `issuer: string`

        - `subject: string`

        - `audience: optional array of string`

        - `ip_address: optional string or null`

        - `user_agent: optional string or null`

      - `FederatedActor object`

        An external identity asserted by a trusted provider — a cloud-provider
        gateway or a customer-registered federation issuer — acting without an
        Anthropic-provisioned account or service account.

        - `type: optional "federated_actor"`

          default: federated_actor

        - `provider: Aws or Azure or Gcp or Oidc`

          - `Aws object`

            Asserting party: the AWS account the organization is bound to.

            - `type: optional "aws"`

              default: aws

            - `account_id: string`

            - `signed_principal: string`

              The AWS-signed ARN of the IAM principal that requested the token.

          - `Azure object`

            Asserting party: the Azure subscription the organization is bound to.

            - `type: optional "azure"`

              default: azure

            - `subscription_id: string`

          - `Gcp object`

            Asserting party: the GCP project the organization is bound to.

            - `type: optional "gcp"`

              default: gcp

            - `project_number: string`

          - `Oidc object`

            Asserting party: a customer-registered OIDC federation issuer.

            - `type: optional "oidc"`

              default: oidc

            - `issuer: optional string or null`

              The federation issuer's URL. Null when the presented credential failed verification.

        - `ip_address: optional string or null`

        - `subject: optional string or null`

          The provider's verified identifier for the caller; its form depends on the provider.

        - `user_agent: optional string or null`

      - `AttestedDeviceActor object`

        An attested mobile device authenticated via Apple App Attest.

        - `type: optional "attested_device_actor"`

          default: attested_device_actor

        - `external_client_id: string`

        - `kid_hash: string`

        - `ip_address: optional string or null`

        - `user_agent: optional string or null`

    - `id: optional string`

      Unique identifier for the activity e.g. 'activity_abcd1234'

    - `created_at: optional string`

      When this activity occurred.

      format: date-time

    - `organization_id: optional string or null`

      Organization ID this activity is associated with

    - `organization_uuid: optional string or null`

      Organization UUID where the activity occurred. Null when the activity is not tied to an organization (for example, login and logout events or calls to the Compliance API).

  - `OrgSSOConnectionActivated object`

    Organization SSO connection was activated.

    - `type: optional "org_sso_connection_activated"`

      default: org_sso_connection_activated

    - `actor: APIActor or UserActor or UnauthenticatedUserActor or 9 more`

      - `APIActor object`

        - `type: optional "api_actor"`

          default: api_actor

        - `api_key_id: string`

        - `ip_address: string`

        - `user_agent: string`

      - `UserActor object`

        - `type: optional "user_actor"`

          default: user_actor

        - `email_address: string`

          format: email

        - `ip_address: string`

        - `user_agent: string`

        - `user_id: string`

      - `UnauthenticatedUserActor object`

        - `type: optional "unauthenticated_user_actor"`

          default: unauthenticated_user_actor

        - `ip_address: string`

        - `user_agent: string`

        - `unauthenticated_email_address: optional string or null`

          format: email

      - `AnthropicActor object`

        - `type: optional "anthropic_actor"`

          default: anthropic_actor

        - `email_address: optional string or null`

          format: email

      - `SystemActor object`

        Automated background processing performed by Anthropic systems, acting
        without a user or customer credential.

        - `type: optional "system_actor"`

          default: system_actor

        - `service: optional string or null`

          Name of the automated process that performed the action, when known.

      - `AgentActor object`

        An agent acting under its own identity rather than a user's.

        - `type: optional "agent_actor"`

          default: agent_actor

        - `agent_id: string`

          The agent's ID, such as "cagt_01HX...".

      - `AdminAPIKeyActor object`

        - `type: optional "admin_api_key_actor"`

          default: admin_api_key_actor

        - `admin_api_key_id: string`

        - `ip_address: string`

        - `user_agent: string`

      - `ServiceAccountActor object`

        - `type: optional "service_account_actor"`

          default: service_account_actor

        - `ip_address: string`

        - `service_account_id: string`

        - `user_agent: string`

      - `ScimDirectorySyncActor object`

        - `type: optional "scim_directory_sync_actor"`

          default: scim_directory_sync_actor

        - `directory_id: string`

        - `workos_event_id: string`

        - `idp_connection_type: optional string or null`

      - `FederatedIdentityActor object`

        A federated external workload authenticated via a verified OIDC token.

        Carries the verified issuer, subject, and audience claims from the
        presented JWT.

        - `type: optional "federated_identity_actor"`

          default: federated_identity_actor

        - `issuer: string`

        - `subject: string`

        - `audience: optional array of string`

        - `ip_address: optional string or null`

        - `user_agent: optional string or null`

      - `FederatedActor object`

        An external identity asserted by a trusted provider — a cloud-provider
        gateway or a customer-registered federation issuer — acting without an
        Anthropic-provisioned account or service account.

        - `type: optional "federated_actor"`

          default: federated_actor

        - `provider: Aws or Azure or Gcp or Oidc`

          - `Aws object`

            Asserting party: the AWS account the organization is bound to.

            - `type: optional "aws"`

              default: aws

            - `account_id: string`

            - `signed_principal: string`

              The AWS-signed ARN of the IAM principal that requested the token.

          - `Azure object`

            Asserting party: the Azure subscription the organization is bound to.

            - `type: optional "azure"`

              default: azure

            - `subscription_id: string`

          - `Gcp object`

            Asserting party: the GCP project the organization is bound to.

            - `type: optional "gcp"`

              default: gcp

            - `project_number: string`

          - `Oidc object`

            Asserting party: a customer-registered OIDC federation issuer.

            - `type: optional "oidc"`

              default: oidc

            - `issuer: optional string or null`

              The federation issuer's URL. Null when the presented credential failed verification.

        - `ip_address: optional string or null`

        - `subject: optional string or null`

          The provider's verified identifier for the caller; its form depends on the provider.

        - `user_agent: optional string or null`

      - `AttestedDeviceActor object`

        An attested mobile device authenticated via Apple App Attest.

        - `type: optional "attested_device_actor"`

          default: attested_device_actor

        - `external_client_id: string`

        - `kid_hash: string`

        - `ip_address: optional string or null`

        - `user_agent: optional string or null`

    - `id: optional string`

      Unique identifier for the activity e.g. 'activity_abcd1234'

    - `connection_id: optional string or null`

      Identifier of the SSO connection that was activated.

    - `connection_type: optional string or null`

      The type of SSO connection that was activated, e.g. "OktaSAML" or "GenericOIDC".

    - `created_at: optional string`

      When this activity occurred.

      format: date-time

    - `organization_id: optional string or null`

      Organization ID this activity is associated with

    - `organization_uuid: optional string or null`

      Organization UUID where the activity occurred. Null when the activity is not tied to an organization (for example, login and logout events or calls to the Compliance API).

  - `OrgSSOConnectionDeactivated object`

    Organization SSO connection was deactivated.

    - `type: optional "org_sso_connection_deactivated"`

      default: org_sso_connection_deactivated

    - `actor: APIActor or UserActor or UnauthenticatedUserActor or 9 more`

      - `APIActor object`

        - `type: optional "api_actor"`

          default: api_actor

        - `api_key_id: string`

        - `ip_address: string`

        - `user_agent: string`

      - `UserActor object`

        - `type: optional "user_actor"`

          default: user_actor

        - `email_address: string`

          format: email

        - `ip_address: string`

        - `user_agent: string`

        - `user_id: string`

      - `UnauthenticatedUserActor object`

        - `type: optional "unauthenticated_user_actor"`

          default: unauthenticated_user_actor

        - `ip_address: string`

        - `user_agent: string`

        - `unauthenticated_email_address: optional string or null`

          format: email

      - `AnthropicActor object`

        - `type: optional "anthropic_actor"`

          default: anthropic_actor

        - `email_address: optional string or null`

          format: email

      - `SystemActor object`

        Automated background processing performed by Anthropic systems, acting
        without a user or customer credential.

        - `type: optional "system_actor"`

          default: system_actor

        - `service: optional string or null`

          Name of the automated process that performed the action, when known.

      - `AgentActor object`

        An agent acting under its own identity rather than a user's.

        - `type: optional "agent_actor"`

          default: agent_actor

        - `agent_id: string`

          The agent's ID, such as "cagt_01HX...".

      - `AdminAPIKeyActor object`

        - `type: optional "admin_api_key_actor"`

          default: admin_api_key_actor

        - `admin_api_key_id: string`

        - `ip_address: string`

        - `user_agent: string`

      - `ServiceAccountActor object`

        - `type: optional "service_account_actor"`

          default: service_account_actor

        - `ip_address: string`

        - `service_account_id: string`

        - `user_agent: string`

      - `ScimDirectorySyncActor object`

        - `type: optional "scim_directory_sync_actor"`

          default: scim_directory_sync_actor

        - `directory_id: string`

        - `workos_event_id: string`

        - `idp_connection_type: optional string or null`

      - `FederatedIdentityActor object`

        A federated external workload authenticated via a verified OIDC token.

        Carries the verified issuer, subject, and audience claims from the
        presented JWT.

        - `type: optional "federated_identity_actor"`

          default: federated_identity_actor

        - `issuer: string`

        - `subject: string`

        - `audience: optional array of string`

        - `ip_address: optional string or null`

        - `user_agent: optional string or null`

      - `FederatedActor object`

        An external identity asserted by a trusted provider — a cloud-provider
        gateway or a customer-registered federation issuer — acting without an
        Anthropic-provisioned account or service account.

        - `type: optional "federated_actor"`

          default: federated_actor

        - `provider: Aws or Azure or Gcp or Oidc`

          - `Aws object`

            Asserting party: the AWS account the organization is bound to.

            - `type: optional "aws"`

              default: aws

            - `account_id: string`

            - `signed_principal: string`

              The AWS-signed ARN of the IAM principal that requested the token.

          - `Azure object`

            Asserting party: the Azure subscription the organization is bound to.

            - `type: optional "azure"`

              default: azure

            - `subscription_id: string`

          - `Gcp object`

            Asserting party: the GCP project the organization is bound to.

            - `type: optional "gcp"`

              default: gcp

            - `project_number: string`

          - `Oidc object`

            Asserting party: a customer-registered OIDC federation issuer.

            - `type: optional "oidc"`

              default: oidc

            - `issuer: optional string or null`

              The federation issuer's URL. Null when the presented credential failed verification.

        - `ip_address: optional string or null`

        - `subject: optional string or null`

          The provider's verified identifier for the caller; its form depends on the provider.

        - `user_agent: optional string or null`

      - `AttestedDeviceActor object`

        An attested mobile device authenticated via Apple App Attest.

        - `type: optional "attested_device_actor"`

          default: attested_device_actor

        - `external_client_id: string`

        - `kid_hash: string`

        - `ip_address: optional string or null`

        - `user_agent: optional string or null`

    - `id: optional string`

      Unique identifier for the activity e.g. 'activity_abcd1234'

    - `connection_id: optional string or null`

      Identifier of the SSO connection that was deactivated.

    - `created_at: optional string`

      When this activity occurred.

      format: date-time

    - `organization_id: optional string or null`

      Organization ID this activity is associated with

    - `organization_uuid: optional string or null`

      Organization UUID where the activity occurred. Null when the activity is not tied to an organization (for example, login and logout events or calls to the Compliance API).

  - `OrgSSOConnectionDeleted object`

    Organization SSO connection was deleted.

    - `type: optional "org_sso_connection_deleted"`

      default: org_sso_connection_deleted

    - `actor: APIActor or UserActor or UnauthenticatedUserActor or 9 more`

      - `APIActor object`

        - `type: optional "api_actor"`

          default: api_actor

        - `api_key_id: string`

        - `ip_address: string`

        - `user_agent: string`

      - `UserActor object`

        - `type: optional "user_actor"`

          default: user_actor

        - `email_address: string`

          format: email

        - `ip_address: string`

        - `user_agent: string`

        - `user_id: string`

      - `UnauthenticatedUserActor object`

        - `type: optional "unauthenticated_user_actor"`

          default: unauthenticated_user_actor

        - `ip_address: string`

        - `user_agent: string`

        - `unauthenticated_email_address: optional string or null`

          format: email

      - `AnthropicActor object`

        - `type: optional "anthropic_actor"`

          default: anthropic_actor

        - `email_address: optional string or null`

          format: email

      - `SystemActor object`

        Automated background processing performed by Anthropic systems, acting
        without a user or customer credential.

        - `type: optional "system_actor"`

          default: system_actor

        - `service: optional string or null`

          Name of the automated process that performed the action, when known.

      - `AgentActor object`

        An agent acting under its own identity rather than a user's.

        - `type: optional "agent_actor"`

          default: agent_actor

        - `agent_id: string`

          The agent's ID, such as "cagt_01HX...".

      - `AdminAPIKeyActor object`

        - `type: optional "admin_api_key_actor"`

          default: admin_api_key_actor

        - `admin_api_key_id: string`

        - `ip_address: string`

        - `user_agent: string`

      - `ServiceAccountActor object`

        - `type: optional "service_account_actor"`

          default: service_account_actor

        - `ip_address: string`

        - `service_account_id: string`

        - `user_agent: string`

      - `ScimDirectorySyncActor object`

        - `type: optional "scim_directory_sync_actor"`

          default: scim_directory_sync_actor

        - `directory_id: string`

        - `workos_event_id: string`

        - `idp_connection_type: optional string or null`

      - `FederatedIdentityActor object`

        A federated external workload authenticated via a verified OIDC token.

        Carries the verified issuer, subject, and audience claims from the
        presented JWT.

        - `type: optional "federated_identity_actor"`

          default: federated_identity_actor

        - `issuer: string`

        - `subject: string`

        - `audience: optional array of string`

        - `ip_address: optional string or null`

        - `user_agent: optional string or null`

      - `FederatedActor object`

        An external identity asserted by a trusted provider — a cloud-provider
        gateway or a customer-registered federation issuer — acting without an
        Anthropic-provisioned account or service account.

        - `type: optional "federated_actor"`

          default: federated_actor

        - `provider: Aws or Azure or Gcp or Oidc`

          - `Aws object`

            Asserting party: the AWS account the organization is bound to.

            - `type: optional "aws"`

              default: aws

            - `account_id: string`

            - `signed_principal: string`

              The AWS-signed ARN of the IAM principal that requested the token.

          - `Azure object`

            Asserting party: the Azure subscription the organization is bound to.

            - `type: optional "azure"`

              default: azure

            - `subscription_id: string`

          - `Gcp object`

            Asserting party: the GCP project the organization is bound to.

            - `type: optional "gcp"`

              default: gcp

            - `project_number: string`

          - `Oidc object`

            Asserting party: a customer-registered OIDC federation issuer.

            - `type: optional "oidc"`

              default: oidc

            - `issuer: optional string or null`

              The federation issuer's URL. Null when the presented credential failed verification.

        - `ip_address: optional string or null`

        - `subject: optional string or null`

          The provider's verified identifier for the caller; its form depends on the provider.

        - `user_agent: optional string or null`

      - `AttestedDeviceActor object`

        An attested mobile device authenticated via Apple App Attest.

        - `type: optional "attested_device_actor"`

          default: attested_device_actor

        - `external_client_id: string`

        - `kid_hash: string`

        - `ip_address: optional string or null`

        - `user_agent: optional string or null`

    - `id: optional string`

      Unique identifier for the activity e.g. 'activity_abcd1234'

    - `connection_id: optional string or null`

      Identifier of the SSO connection that was deleted.

    - `created_at: optional string`

      When this activity occurred.

      format: date-time

    - `organization_id: optional string or null`

      Organization ID this activity is associated with

    - `organization_uuid: optional string or null`

      Organization UUID where the activity occurred. Null when the activity is not tied to an organization (for example, login and logout events or calls to the Compliance API).

  - `OrgSSOGroupRoleMappingsUpdated object`

    Organization SSO group role mappings were updated.

    - `type: optional "org_sso_group_role_mappings_updated"`

      default: org_sso_group_role_mappings_updated

    - `actor: APIActor or UserActor or UnauthenticatedUserActor or 9 more`

      - `APIActor object`

        - `type: optional "api_actor"`

          default: api_actor

        - `api_key_id: string`

        - `ip_address: string`

        - `user_agent: string`

      - `UserActor object`

        - `type: optional "user_actor"`

          default: user_actor

        - `email_address: string`

          format: email

        - `ip_address: string`

        - `user_agent: string`

        - `user_id: string`

      - `UnauthenticatedUserActor object`

        - `type: optional "unauthenticated_user_actor"`

          default: unauthenticated_user_actor

        - `ip_address: string`

        - `user_agent: string`

        - `unauthenticated_email_address: optional string or null`

          format: email

      - `AnthropicActor object`

        - `type: optional "anthropic_actor"`

          default: anthropic_actor

        - `email_address: optional string or null`

          format: email

      - `SystemActor object`

        Automated background processing performed by Anthropic systems, acting
        without a user or customer credential.

        - `type: optional "system_actor"`

          default: system_actor

        - `service: optional string or null`

          Name of the automated process that performed the action, when known.

      - `AgentActor object`

        An agent acting under its own identity rather than a user's.

        - `type: optional "agent_actor"`

          default: agent_actor

        - `agent_id: string`

          The agent's ID, such as "cagt_01HX...".

      - `AdminAPIKeyActor object`

        - `type: optional "admin_api_key_actor"`

          default: admin_api_key_actor

        - `admin_api_key_id: string`

        - `ip_address: string`

        - `user_agent: string`

      - `ServiceAccountActor object`

        - `type: optional "service_account_actor"`

          default: service_account_actor

        - `ip_address: string`

        - `service_account_id: string`

        - `user_agent: string`

      - `ScimDirectorySyncActor object`

        - `type: optional "scim_directory_sync_actor"`

          default: scim_directory_sync_actor

        - `directory_id: string`

        - `workos_event_id: string`

        - `idp_connection_type: optional string or null`

      - `FederatedIdentityActor object`

        A federated external workload authenticated via a verified OIDC token.

        Carries the verified issuer, subject, and audience claims from the
        presented JWT.

        - `type: optional "federated_identity_actor"`

          default: federated_identity_actor

        - `issuer: string`

        - `subject: string`

        - `audience: optional array of string`

        - `ip_address: optional string or null`

        - `user_agent: optional string or null`

      - `FederatedActor object`

        An external identity asserted by a trusted provider — a cloud-provider
        gateway or a customer-registered federation issuer — acting without an
        Anthropic-provisioned account or service account.

        - `type: optional "federated_actor"`

          default: federated_actor

        - `provider: Aws or Azure or Gcp or Oidc`

          - `Aws object`

            Asserting party: the AWS account the organization is bound to.

            - `type: optional "aws"`

              default: aws

            - `account_id: string`

            - `signed_principal: string`

              The AWS-signed ARN of the IAM principal that requested the token.

          - `Azure object`

            Asserting party: the Azure subscription the organization is bound to.

            - `type: optional "azure"`

              default: azure

            - `subscription_id: string`

          - `Gcp object`

            Asserting party: the GCP project the organization is bound to.

            - `type: optional "gcp"`

              default: gcp

            - `project_number: string`

          - `Oidc object`

            Asserting party: a customer-registered OIDC federation issuer.

            - `type: optional "oidc"`

              default: oidc

            - `issuer: optional string or null`

              The federation issuer's URL. Null when the presented credential failed verification.

        - `ip_address: optional string or null`

        - `subject: optional string or null`

          The provider's verified identifier for the caller; its form depends on the provider.

        - `user_agent: optional string or null`

      - `AttestedDeviceActor object`

        An attested mobile device authenticated via Apple App Attest.

        - `type: optional "attested_device_actor"`

          default: attested_device_actor

        - `external_client_id: string`

        - `kid_hash: string`

        - `ip_address: optional string or null`

        - `user_agent: optional string or null`

    - `id: optional string`

      Unique identifier for the activity e.g. 'activity_abcd1234'

    - `created_at: optional string`

      When this activity occurred.

      format: date-time

    - `organization_id: optional string or null`

      Organization ID this activity is associated with

    - `organization_uuid: optional string or null`

      Organization UUID where the activity occurred. Null when the activity is not tied to an organization (for example, login and logout events or calls to the Compliance API).

  - `OrgSSOProvisioningModeChanged object`

    Organization SSO provisioning mode was changed.

    - `type: optional "org_sso_provisioning_mode_changed"`

      default: org_sso_provisioning_mode_changed

    - `actor: APIActor or UserActor or UnauthenticatedUserActor or 9 more`

      - `APIActor object`

        - `type: optional "api_actor"`

          default: api_actor

        - `api_key_id: string`

        - `ip_address: string`

        - `user_agent: string`

      - `UserActor object`

        - `type: optional "user_actor"`

          default: user_actor

        - `email_address: string`

          format: email

        - `ip_address: string`

        - `user_agent: string`

        - `user_id: string`

      - `UnauthenticatedUserActor object`

        - `type: optional "unauthenticated_user_actor"`

          default: unauthenticated_user_actor

        - `ip_address: string`

        - `user_agent: string`

        - `unauthenticated_email_address: optional string or null`

          format: email

      - `AnthropicActor object`

        - `type: optional "anthropic_actor"`

          default: anthropic_actor

        - `email_address: optional string or null`

          format: email

      - `SystemActor object`

        Automated background processing performed by Anthropic systems, acting
        without a user or customer credential.

        - `type: optional "system_actor"`

          default: system_actor

        - `service: optional string or null`

          Name of the automated process that performed the action, when known.

      - `AgentActor object`

        An agent acting under its own identity rather than a user's.

        - `type: optional "agent_actor"`

          default: agent_actor

        - `agent_id: string`

          The agent's ID, such as "cagt_01HX...".

      - `AdminAPIKeyActor object`

        - `type: optional "admin_api_key_actor"`

          default: admin_api_key_actor

        - `admin_api_key_id: string`

        - `ip_address: string`

        - `user_agent: string`

      - `ServiceAccountActor object`

        - `type: optional "service_account_actor"`

          default: service_account_actor

        - `ip_address: string`

        - `service_account_id: string`

        - `user_agent: string`

      - `ScimDirectorySyncActor object`

        - `type: optional "scim_directory_sync_actor"`

          default: scim_directory_sync_actor

        - `directory_id: string`

        - `workos_event_id: string`

        - `idp_connection_type: optional string or null`

      - `FederatedIdentityActor object`

        A federated external workload authenticated via a verified OIDC token.

        Carries the verified issuer, subject, and audience claims from the
        presented JWT.

        - `type: optional "federated_identity_actor"`

          default: federated_identity_actor

        - `issuer: string`

        - `subject: string`

        - `audience: optional array of string`

        - `ip_address: optional string or null`

        - `user_agent: optional string or null`

      - `FederatedActor object`

        An external identity asserted by a trusted provider — a cloud-provider
        gateway or a customer-registered federation issuer — acting without an
        Anthropic-provisioned account or service account.

        - `type: optional "federated_actor"`

          default: federated_actor

        - `provider: Aws or Azure or Gcp or Oidc`

          - `Aws object`

            Asserting party: the AWS account the organization is bound to.

            - `type: optional "aws"`

              default: aws

            - `account_id: string`

            - `signed_principal: string`

              The AWS-signed ARN of the IAM principal that requested the token.

          - `Azure object`

            Asserting party: the Azure subscription the organization is bound to.

            - `type: optional "azure"`

              default: azure

            - `subscription_id: string`

          - `Gcp object`

            Asserting party: the GCP project the organization is bound to.

            - `type: optional "gcp"`

              default: gcp

            - `project_number: string`

          - `Oidc object`

            Asserting party: a customer-registered OIDC federation issuer.

            - `type: optional "oidc"`

              default: oidc

            - `issuer: optional string or null`

              The federation issuer's URL. Null when the presented credential failed verification.

        - `ip_address: optional string or null`

        - `subject: optional string or null`

          The provider's verified identifier for the caller; its form depends on the provider.

        - `user_agent: optional string or null`

      - `AttestedDeviceActor object`

        An attested mobile device authenticated via Apple App Attest.

        - `type: optional "attested_device_actor"`

          default: attested_device_actor

        - `external_client_id: string`

        - `kid_hash: string`

        - `ip_address: optional string or null`

        - `user_agent: optional string or null`

    - `id: optional string`

      Unique identifier for the activity e.g. 'activity_abcd1234'

    - `created_at: optional string`

      When this activity occurred.

      format: date-time

    - `new_mode: optional string or null`

      The SSO provisioning mode after this change, e.g. "LOGIN_ONLY", "JIT_PERMISSIVE", "JIT_ADVANCED", "SCIM_PERMISSIVE", or "SCIM_ADVANCED".

    - `organization_id: optional string or null`

      Organization ID this activity is associated with

    - `organization_uuid: optional string or null`

      Organization UUID where the activity occurred. Null when the activity is not tied to an organization (for example, login and logout events or calls to the Compliance API).

    - `previous_mode: optional string or null`

      The SSO provisioning mode before this change, e.g. "LOGIN_ONLY", "JIT_PERMISSIVE", "JIT_ADVANCED", "SCIM_PERMISSIVE", or "SCIM_ADVANCED".

  - `OrgSSOScimWelcomeEmailToggled object`

    Organization SCIM-provisioned welcome email was toggled.

    - `type: optional "org_sso_scim_welcome_email_toggled"`

      default: org_sso_scim_welcome_email_toggled

    - `actor: APIActor or UserActor or UnauthenticatedUserActor or 9 more`

      - `APIActor object`

        - `type: optional "api_actor"`

          default: api_actor

        - `api_key_id: string`

        - `ip_address: string`

        - `user_agent: string`

      - `UserActor object`

        - `type: optional "user_actor"`

          default: user_actor

        - `email_address: string`

          format: email

        - `ip_address: string`

        - `user_agent: string`

        - `user_id: string`

      - `UnauthenticatedUserActor object`

        - `type: optional "unauthenticated_user_actor"`

          default: unauthenticated_user_actor

        - `ip_address: string`

        - `user_agent: string`

        - `unauthenticated_email_address: optional string or null`

          format: email

      - `AnthropicActor object`

        - `type: optional "anthropic_actor"`

          default: anthropic_actor

        - `email_address: optional string or null`

          format: email

      - `SystemActor object`

        Automated background processing performed by Anthropic systems, acting
        without a user or customer credential.

        - `type: optional "system_actor"`

          default: system_actor

        - `service: optional string or null`

          Name of the automated process that performed the action, when known.

      - `AgentActor object`

        An agent acting under its own identity rather than a user's.

        - `type: optional "agent_actor"`

          default: agent_actor

        - `agent_id: string`

          The agent's ID, such as "cagt_01HX...".

      - `AdminAPIKeyActor object`

        - `type: optional "admin_api_key_actor"`

          default: admin_api_key_actor

        - `admin_api_key_id: string`

        - `ip_address: string`

        - `user_agent: string`

      - `ServiceAccountActor object`

        - `type: optional "service_account_actor"`

          default: service_account_actor

        - `ip_address: string`

        - `service_account_id: string`

        - `user_agent: string`

      - `ScimDirectorySyncActor object`

        - `type: optional "scim_directory_sync_actor"`

          default: scim_directory_sync_actor

        - `directory_id: string`

        - `workos_event_id: string`

        - `idp_connection_type: optional string or null`

      - `FederatedIdentityActor object`

        A federated external workload authenticated via a verified OIDC token.

        Carries the verified issuer, subject, and audience claims from the
        presented JWT.

        - `type: optional "federated_identity_actor"`

          default: federated_identity_actor

        - `issuer: string`

        - `subject: string`

        - `audience: optional array of string`

        - `ip_address: optional string or null`

        - `user_agent: optional string or null`

      - `FederatedActor object`

        An external identity asserted by a trusted provider — a cloud-provider
        gateway or a customer-registered federation issuer — acting without an
        Anthropic-provisioned account or service account.

        - `type: optional "federated_actor"`

          default: federated_actor

        - `provider: Aws or Azure or Gcp or Oidc`

          - `Aws object`

            Asserting party: the AWS account the organization is bound to.

            - `type: optional "aws"`

              default: aws

            - `account_id: string`

            - `signed_principal: string`

              The AWS-signed ARN of the IAM principal that requested the token.

          - `Azure object`

            Asserting party: the Azure subscription the organization is bound to.

            - `type: optional "azure"`

              default: azure

            - `subscription_id: string`

          - `Gcp object`

            Asserting party: the GCP project the organization is bound to.

            - `type: optional "gcp"`

              default: gcp

            - `project_number: string`

          - `Oidc object`

            Asserting party: a customer-registered OIDC federation issuer.

            - `type: optional "oidc"`

              default: oidc

            - `issuer: optional string or null`

              The federation issuer's URL. Null when the presented credential failed verification.

        - `ip_address: optional string or null`

        - `subject: optional string or null`

          The provider's verified identifier for the caller; its form depends on the provider.

        - `user_agent: optional string or null`

      - `AttestedDeviceActor object`

        An attested mobile device authenticated via Apple App Attest.

        - `type: optional "attested_device_actor"`

          default: attested_device_actor

        - `external_client_id: string`

        - `kid_hash: string`

        - `ip_address: optional string or null`

        - `user_agent: optional string or null`

    - `enabled: boolean`

      Whether the SCIM welcome email is enabled after this change.

    - `id: optional string`

      Unique identifier for the activity e.g. 'activity_abcd1234'

    - `created_at: optional string`

      When this activity occurred.

      format: date-time

    - `organization_id: optional string or null`

      Organization ID this activity is associated with

    - `organization_uuid: optional string or null`

      Organization UUID where the activity occurred. Null when the activity is not tied to an organization (for example, login and logout events or calls to the Compliance API).

    - `previous_enabled: optional boolean or null`

      Whether the SCIM welcome email was enabled before this change.

  - `OrgSSOSeatTierAssignmentToggled object`

    Organization SSO seat tier assignment was toggled.

    - `type: optional "org_sso_seat_tier_assignment_toggled"`

      default: org_sso_seat_tier_assignment_toggled

    - `actor: APIActor or UserActor or UnauthenticatedUserActor or 9 more`

      - `APIActor object`

        - `type: optional "api_actor"`

          default: api_actor

        - `api_key_id: string`

        - `ip_address: string`

        - `user_agent: string`

      - `UserActor object`

        - `type: optional "user_actor"`

          default: user_actor

        - `email_address: string`

          format: email

        - `ip_address: string`

        - `user_agent: string`

        - `user_id: string`

      - `UnauthenticatedUserActor object`

        - `type: optional "unauthenticated_user_actor"`

          default: unauthenticated_user_actor

        - `ip_address: string`

        - `user_agent: string`

        - `unauthenticated_email_address: optional string or null`

          format: email

      - `AnthropicActor object`

        - `type: optional "anthropic_actor"`

          default: anthropic_actor

        - `email_address: optional string or null`

          format: email

      - `SystemActor object`

        Automated background processing performed by Anthropic systems, acting
        without a user or customer credential.

        - `type: optional "system_actor"`

          default: system_actor

        - `service: optional string or null`

          Name of the automated process that performed the action, when known.

      - `AgentActor object`

        An agent acting under its own identity rather than a user's.

        - `type: optional "agent_actor"`

          default: agent_actor

        - `agent_id: string`

          The agent's ID, such as "cagt_01HX...".

      - `AdminAPIKeyActor object`

        - `type: optional "admin_api_key_actor"`

          default: admin_api_key_actor

        - `admin_api_key_id: string`

        - `ip_address: string`

        - `user_agent: string`

      - `ServiceAccountActor object`

        - `type: optional "service_account_actor"`

          default: service_account_actor

        - `ip_address: string`

        - `service_account_id: string`

        - `user_agent: string`

      - `ScimDirectorySyncActor object`

        - `type: optional "scim_directory_sync_actor"`

          default: scim_directory_sync_actor

        - `directory_id: string`

        - `workos_event_id: string`

        - `idp_connection_type: optional string or null`

      - `FederatedIdentityActor object`

        A federated external workload authenticated via a verified OIDC token.

        Carries the verified issuer, subject, and audience claims from the
        presented JWT.

        - `type: optional "federated_identity_actor"`

          default: federated_identity_actor

        - `issuer: string`

        - `subject: string`

        - `audience: optional array of string`

        - `ip_address: optional string or null`

        - `user_agent: optional string or null`

      - `FederatedActor object`

        An external identity asserted by a trusted provider — a cloud-provider
        gateway or a customer-registered federation issuer — acting without an
        Anthropic-provisioned account or service account.

        - `type: optional "federated_actor"`

          default: federated_actor

        - `provider: Aws or Azure or Gcp or Oidc`

          - `Aws object`

            Asserting party: the AWS account the organization is bound to.

            - `type: optional "aws"`

              default: aws

            - `account_id: string`

            - `signed_principal: string`

              The AWS-signed ARN of the IAM principal that requested the token.

          - `Azure object`

            Asserting party: the Azure subscription the organization is bound to.

            - `type: optional "azure"`

              default: azure

            - `subscription_id: string`

          - `Gcp object`

            Asserting party: the GCP project the organization is bound to.

            - `type: optional "gcp"`

              default: gcp

            - `project_number: string`

          - `Oidc object`

            Asserting party: a customer-registered OIDC federation issuer.

            - `type: optional "oidc"`

              default: oidc

            - `issuer: optional string or null`

              The federation issuer's URL. Null when the presented credential failed verification.

        - `ip_address: optional string or null`

        - `subject: optional string or null`

          The provider's verified identifier for the caller; its form depends on the provider.

        - `user_agent: optional string or null`

      - `AttestedDeviceActor object`

        An attested mobile device authenticated via Apple App Attest.

        - `type: optional "attested_device_actor"`

          default: attested_device_actor

        - `external_client_id: string`

        - `kid_hash: string`

        - `ip_address: optional string or null`

        - `user_agent: optional string or null`

    - `enabled: boolean`

      Whether SSO seat tier assignment is enabled after this change.

    - `id: optional string`

      Unique identifier for the activity e.g. 'activity_abcd1234'

    - `created_at: optional string`

      When this activity occurred.

      format: date-time

    - `organization_id: optional string or null`

      Organization ID this activity is associated with

    - `organization_uuid: optional string or null`

      Organization UUID where the activity occurred. Null when the activity is not tied to an organization (for example, login and logout events or calls to the Compliance API).

    - `previous_enabled: optional boolean or null`

      Whether SSO seat tier assignment was enabled before this change.

  - `OrgSSOSeatTierMappingsUpdated object`

    Organization SSO seat tier mappings were updated.

    - `type: optional "org_sso_seat_tier_mappings_updated"`

      default: org_sso_seat_tier_mappings_updated

    - `actor: APIActor or UserActor or UnauthenticatedUserActor or 9 more`

      - `APIActor object`

        - `type: optional "api_actor"`

          default: api_actor

        - `api_key_id: string`

        - `ip_address: string`

        - `user_agent: string`

      - `UserActor object`

        - `type: optional "user_actor"`

          default: user_actor

        - `email_address: string`

          format: email

        - `ip_address: string`

        - `user_agent: string`

        - `user_id: string`

      - `UnauthenticatedUserActor object`

        - `type: optional "unauthenticated_user_actor"`

          default: unauthenticated_user_actor

        - `ip_address: string`

        - `user_agent: string`

        - `unauthenticated_email_address: optional string or null`

          format: email

      - `AnthropicActor object`

        - `type: optional "anthropic_actor"`

          default: anthropic_actor

        - `email_address: optional string or null`

          format: email

      - `SystemActor object`

        Automated background processing performed by Anthropic systems, acting
        without a user or customer credential.

        - `type: optional "system_actor"`

          default: system_actor

        - `service: optional string or null`

          Name of the automated process that performed the action, when known.

      - `AgentActor object`

        An agent acting under its own identity rather than a user's.

        - `type: optional "agent_actor"`

          default: agent_actor

        - `agent_id: string`

          The agent's ID, such as "cagt_01HX...".

      - `AdminAPIKeyActor object`

        - `type: optional "admin_api_key_actor"`

          default: admin_api_key_actor

        - `admin_api_key_id: string`

        - `ip_address: string`

        - `user_agent: string`

      - `ServiceAccountActor object`

        - `type: optional "service_account_actor"`

          default: service_account_actor

        - `ip_address: string`

        - `service_account_id: string`

        - `user_agent: string`

      - `ScimDirectorySyncActor object`

        - `type: optional "scim_directory_sync_actor"`

          default: scim_directory_sync_actor

        - `directory_id: string`

        - `workos_event_id: string`

        - `idp_connection_type: optional string or null`

      - `FederatedIdentityActor object`

        A federated external workload authenticated via a verified OIDC token.

        Carries the verified issuer, subject, and audience claims from the
        presented JWT.

        - `type: optional "federated_identity_actor"`

          default: federated_identity_actor

        - `issuer: string`

        - `subject: string`

        - `audience: optional array of string`

        - `ip_address: optional string or null`

        - `user_agent: optional string or null`

      - `FederatedActor object`

        An external identity asserted by a trusted provider — a cloud-provider
        gateway or a customer-registered federation issuer — acting without an
        Anthropic-provisioned account or service account.

        - `type: optional "federated_actor"`

          default: federated_actor

        - `provider: Aws or Azure or Gcp or Oidc`

          - `Aws object`

            Asserting party: the AWS account the organization is bound to.

            - `type: optional "aws"`

              default: aws

            - `account_id: string`

            - `signed_principal: string`

              The AWS-signed ARN of the IAM principal that requested the token.

          - `Azure object`

            Asserting party: the Azure subscription the organization is bound to.

            - `type: optional "azure"`

              default: azure

            - `subscription_id: string`

          - `Gcp object`

            Asserting party: the GCP project the organization is bound to.

            - `type: optional "gcp"`

              default: gcp

            - `project_number: string`

          - `Oidc object`

            Asserting party: a customer-registered OIDC federation issuer.

            - `type: optional "oidc"`

              default: oidc

            - `issuer: optional string or null`

              The federation issuer's URL. Null when the presented credential failed verification.

        - `ip_address: optional string or null`

        - `subject: optional string or null`

          The provider's verified identifier for the caller; its form depends on the provider.

        - `user_agent: optional string or null`

      - `AttestedDeviceActor object`

        An attested mobile device authenticated via Apple App Attest.

        - `type: optional "attested_device_actor"`

          default: attested_device_actor

        - `external_client_id: string`

        - `kid_hash: string`

        - `ip_address: optional string or null`

        - `user_agent: optional string or null`

    - `id: optional string`

      Unique identifier for the activity e.g. 'activity_abcd1234'

    - `created_at: optional string`

      When this activity occurred.

      format: date-time

    - `current_mappings: optional array of object or null`

      Identity provider group to seat tier mappings after this change.

      - `idp_group_name: string`

        Name of the identity provider group.

      - `seat_tier: optional string or null`

        Seat tier assigned to members of the identity provider group, or null if the mapping assigns no seat.

    - `organization_id: optional string or null`

      Organization ID this activity is associated with

    - `organization_uuid: optional string or null`

      Organization UUID where the activity occurred. Null when the activity is not tied to an organization (for example, login and logout events or calls to the Compliance API).

    - `previous_mappings: optional array of object or null`

      Identity provider group to seat tier mappings before this change.

      - `idp_group_name: string`

        Name of the identity provider group.

      - `seat_tier: optional string or null`

        Seat tier assigned to members of the identity provider group, or null if the mapping assigns no seat.

  - `OrgSSOToggled object`

    Organization SSO was toggled on or off.

    - `type: optional "org_sso_toggled"`

      default: org_sso_toggled

    - `actor: APIActor or UserActor or UnauthenticatedUserActor or 9 more`

      - `APIActor object`

        - `type: optional "api_actor"`

          default: api_actor

        - `api_key_id: string`

        - `ip_address: string`

        - `user_agent: string`

      - `UserActor object`

        - `type: optional "user_actor"`

          default: user_actor

        - `email_address: string`

          format: email

        - `ip_address: string`

        - `user_agent: string`

        - `user_id: string`

      - `UnauthenticatedUserActor object`

        - `type: optional "unauthenticated_user_actor"`

          default: unauthenticated_user_actor

        - `ip_address: string`

        - `user_agent: string`

        - `unauthenticated_email_address: optional string or null`

          format: email

      - `AnthropicActor object`

        - `type: optional "anthropic_actor"`

          default: anthropic_actor

        - `email_address: optional string or null`

          format: email

      - `SystemActor object`

        Automated background processing performed by Anthropic systems, acting
        without a user or customer credential.

        - `type: optional "system_actor"`

          default: system_actor

        - `service: optional string or null`

          Name of the automated process that performed the action, when known.

      - `AgentActor object`

        An agent acting under its own identity rather than a user's.

        - `type: optional "agent_actor"`

          default: agent_actor

        - `agent_id: string`

          The agent's ID, such as "cagt_01HX...".

      - `AdminAPIKeyActor object`

        - `type: optional "admin_api_key_actor"`

          default: admin_api_key_actor

        - `admin_api_key_id: string`

        - `ip_address: string`

        - `user_agent: string`

      - `ServiceAccountActor object`

        - `type: optional "service_account_actor"`

          default: service_account_actor

        - `ip_address: string`

        - `service_account_id: string`

        - `user_agent: string`

      - `ScimDirectorySyncActor object`

        - `type: optional "scim_directory_sync_actor"`

          default: scim_directory_sync_actor

        - `directory_id: string`

        - `workos_event_id: string`

        - `idp_connection_type: optional string or null`

      - `FederatedIdentityActor object`

        A federated external workload authenticated via a verified OIDC token.

        Carries the verified issuer, subject, and audience claims from the
        presented JWT.

        - `type: optional "federated_identity_actor"`

          default: federated_identity_actor

        - `issuer: string`

        - `subject: string`

        - `audience: optional array of string`

        - `ip_address: optional string or null`

        - `user_agent: optional string or null`

      - `FederatedActor object`

        An external identity asserted by a trusted provider — a cloud-provider
        gateway or a customer-registered federation issuer — acting without an
        Anthropic-provisioned account or service account.

        - `type: optional "federated_actor"`

          default: federated_actor

        - `provider: Aws or Azure or Gcp or Oidc`

          - `Aws object`

            Asserting party: the AWS account the organization is bound to.

            - `type: optional "aws"`

              default: aws

            - `account_id: string`

            - `signed_principal: string`

              The AWS-signed ARN of the IAM principal that requested the token.

          - `Azure object`

            Asserting party: the Azure subscription the organization is bound to.

            - `type: optional "azure"`

              default: azure

            - `subscription_id: string`

          - `Gcp object`

            Asserting party: the GCP project the organization is bound to.

            - `type: optional "gcp"`

              default: gcp

            - `project_number: string`

          - `Oidc object`

            Asserting party: a customer-registered OIDC federation issuer.

            - `type: optional "oidc"`

              default: oidc

            - `issuer: optional string or null`

              The federation issuer's URL. Null when the presented credential failed verification.

        - `ip_address: optional string or null`

        - `subject: optional string or null`

          The provider's verified identifier for the caller; its form depends on the provider.

        - `user_agent: optional string or null`

      - `AttestedDeviceActor object`

        An attested mobile device authenticated via Apple App Attest.

        - `type: optional "attested_device_actor"`

          default: attested_device_actor

        - `external_client_id: string`

        - `kid_hash: string`

        - `ip_address: optional string or null`

        - `user_agent: optional string or null`

    - `enabled: boolean`

      Whether SSO login is enforced after this change.

    - `id: optional string`

      Unique identifier for the activity e.g. 'activity_abcd1234'

    - `created_at: optional string`

      When this activity occurred.

      format: date-time

    - `organization_id: optional string or null`

      Organization ID this activity is associated with

    - `organization_uuid: optional string or null`

      Organization UUID where the activity occurred. Null when the activity is not tied to an organization (for example, login and logout events or calls to the Compliance API).

  - `OrgSecurityControlAttestationUpdated object`

    The organization's attestation for a security control was recorded, changed, renewed or cleared by an administrator, or was ended automatically.

    - `type: optional "org_security_control_attestation_updated"`

      default: org_security_control_attestation_updated

    - `action: "attested" or "changed" or "cleared" or 3 more`

      What happened to the attestation.

      - `"attested"`

        An administrator recorded an attestation for a control that had none.

      - `"changed"`

        An administrator replaced the attestation, either with another status or, when `status` and `previous_status` are equal, with the same status, as with `renewed`.

      - `"cleared"`

        An administrator removed the attestation.

      - `"lapsed"`

        The attestation was ended automatically, not by an administrator. This activity can be later than the change that ended the attestation, and a change that could end an attestation was not always followed by this activity.

      - `"renewed"`

        An administrator saved the attestation again with the same status. Such a save can also be recorded as `changed`.

      - `"unspecified"`

        Not used. No activity is recorded with this value.

    - `actor: APIActor or UserActor or UnauthenticatedUserActor or 9 more`

      - `APIActor object`

        - `type: optional "api_actor"`

          default: api_actor

        - `api_key_id: string`

        - `ip_address: string`

        - `user_agent: string`

      - `UserActor object`

        - `type: optional "user_actor"`

          default: user_actor

        - `email_address: string`

          format: email

        - `ip_address: string`

        - `user_agent: string`

        - `user_id: string`

      - `UnauthenticatedUserActor object`

        - `type: optional "unauthenticated_user_actor"`

          default: unauthenticated_user_actor

        - `ip_address: string`

        - `user_agent: string`

        - `unauthenticated_email_address: optional string or null`

          format: email

      - `AnthropicActor object`

        - `type: optional "anthropic_actor"`

          default: anthropic_actor

        - `email_address: optional string or null`

          format: email

      - `SystemActor object`

        Automated background processing performed by Anthropic systems, acting
        without a user or customer credential.

        - `type: optional "system_actor"`

          default: system_actor

        - `service: optional string or null`

          Name of the automated process that performed the action, when known.

      - `AgentActor object`

        An agent acting under its own identity rather than a user's.

        - `type: optional "agent_actor"`

          default: agent_actor

        - `agent_id: string`

          The agent's ID, such as "cagt_01HX...".

      - `AdminAPIKeyActor object`

        - `type: optional "admin_api_key_actor"`

          default: admin_api_key_actor

        - `admin_api_key_id: string`

        - `ip_address: string`

        - `user_agent: string`

      - `ServiceAccountActor object`

        - `type: optional "service_account_actor"`

          default: service_account_actor

        - `ip_address: string`

        - `service_account_id: string`

        - `user_agent: string`

      - `ScimDirectorySyncActor object`

        - `type: optional "scim_directory_sync_actor"`

          default: scim_directory_sync_actor

        - `directory_id: string`

        - `workos_event_id: string`

        - `idp_connection_type: optional string or null`

      - `FederatedIdentityActor object`

        A federated external workload authenticated via a verified OIDC token.

        Carries the verified issuer, subject, and audience claims from the
        presented JWT.

        - `type: optional "federated_identity_actor"`

          default: federated_identity_actor

        - `issuer: string`

        - `subject: string`

        - `audience: optional array of string`

        - `ip_address: optional string or null`

        - `user_agent: optional string or null`

      - `FederatedActor object`

        An external identity asserted by a trusted provider — a cloud-provider
        gateway or a customer-registered federation issuer — acting without an
        Anthropic-provisioned account or service account.

        - `type: optional "federated_actor"`

          default: federated_actor

        - `provider: Aws or Azure or Gcp or Oidc`

          - `Aws object`

            Asserting party: the AWS account the organization is bound to.

            - `type: optional "aws"`

              default: aws

            - `account_id: string`

            - `signed_principal: string`

              The AWS-signed ARN of the IAM principal that requested the token.

          - `Azure object`

            Asserting party: the Azure subscription the organization is bound to.

            - `type: optional "azure"`

              default: azure

            - `subscription_id: string`

          - `Gcp object`

            Asserting party: the GCP project the organization is bound to.

            - `type: optional "gcp"`

              default: gcp

            - `project_number: string`

          - `Oidc object`

            Asserting party: a customer-registered OIDC federation issuer.

            - `type: optional "oidc"`

              default: oidc

            - `issuer: optional string or null`

              The federation issuer's URL. Null when the presented credential failed verification.

        - `ip_address: optional string or null`

        - `subject: optional string or null`

          The provider's verified identifier for the caller; its form depends on the provider.

        - `user_agent: optional string or null`

      - `AttestedDeviceActor object`

        An attested mobile device authenticated via Apple App Attest.

        - `type: optional "attested_device_actor"`

          default: attested_device_actor

        - `external_client_id: string`

        - `kid_hash: string`

        - `ip_address: optional string or null`

        - `user_agent: optional string or null`

    - `control: string`

      The identifier of the security control the attestation applies to, for example "oauth_conditional_access".

    - `id: optional string`

      Unique identifier for the activity e.g. 'activity_abcd1234'

    - `created_at: optional string`

      When this activity occurred.

      format: date-time

    - `organization_id: optional string or null`

      Organization ID this activity is associated with

    - `organization_uuid: optional string or null`

      Organization UUID where the activity occurred. Null when the activity is not tied to an organization (for example, login and logout events or calls to the Compliance API).

    - `previous_status: optional "accepted_risk" or "completed" or "control_failed" or "unspecified" or null`

      The status before this change; absent when action is "attested".

      - `"accepted_risk"`

        An administrator attested that the organization accepts the risk of not meeting the control.

      - `"completed"`

        An administrator attested that the organization meets the control.

      - `"control_failed"`

        An administrator attested that the organization does not meet the control.

      - `"unspecified"`

        Not used. No activity is recorded with this value.

    - `review_date: optional string or null`

      The UTC day (ISO 8601 date) on which the attestation was due to stop taking effect; absent when it had no end date or was cleared.

    - `status: optional "accepted_risk" or "completed" or "control_failed" or "unspecified" or null`

      The attested status; absent when the attestation was cleared.

      - `"accepted_risk"`

        An administrator attested that the organization accepts the risk of not meeting the control.

      - `"completed"`

        An administrator attested that the organization meets the control.

      - `"control_failed"`

        An administrator attested that the organization does not meet the control.

      - `"unspecified"`

        Not used. No activity is recorded with this value.

  - `OrgSyncDeletingSynchronizedFilesStarted object`

    Organization started deleting synchronized files.

    - `type: optional "org_sync_deleting_synchronized_files_started"`

      default: org_sync_deleting_synchronized_files_started

    - `actor: APIActor or UserActor or UnauthenticatedUserActor or 9 more`

      - `APIActor object`

        - `type: optional "api_actor"`

          default: api_actor

        - `api_key_id: string`

        - `ip_address: string`

        - `user_agent: string`

      - `UserActor object`

        - `type: optional "user_actor"`

          default: user_actor

        - `email_address: string`

          format: email

        - `ip_address: string`

        - `user_agent: string`

        - `user_id: string`

      - `UnauthenticatedUserActor object`

        - `type: optional "unauthenticated_user_actor"`

          default: unauthenticated_user_actor

        - `ip_address: string`

        - `user_agent: string`

        - `unauthenticated_email_address: optional string or null`

          format: email

      - `AnthropicActor object`

        - `type: optional "anthropic_actor"`

          default: anthropic_actor

        - `email_address: optional string or null`

          format: email

      - `SystemActor object`

        Automated background processing performed by Anthropic systems, acting
        without a user or customer credential.

        - `type: optional "system_actor"`

          default: system_actor

        - `service: optional string or null`

          Name of the automated process that performed the action, when known.

      - `AgentActor object`

        An agent acting under its own identity rather than a user's.

        - `type: optional "agent_actor"`

          default: agent_actor

        - `agent_id: string`

          The agent's ID, such as "cagt_01HX...".

      - `AdminAPIKeyActor object`

        - `type: optional "admin_api_key_actor"`

          default: admin_api_key_actor

        - `admin_api_key_id: string`

        - `ip_address: string`

        - `user_agent: string`

      - `ServiceAccountActor object`

        - `type: optional "service_account_actor"`

          default: service_account_actor

        - `ip_address: string`

        - `service_account_id: string`

        - `user_agent: string`

      - `ScimDirectorySyncActor object`

        - `type: optional "scim_directory_sync_actor"`

          default: scim_directory_sync_actor

        - `directory_id: string`

        - `workos_event_id: string`

        - `idp_connection_type: optional string or null`

      - `FederatedIdentityActor object`

        A federated external workload authenticated via a verified OIDC token.

        Carries the verified issuer, subject, and audience claims from the
        presented JWT.

        - `type: optional "federated_identity_actor"`

          default: federated_identity_actor

        - `issuer: string`

        - `subject: string`

        - `audience: optional array of string`

        - `ip_address: optional string or null`

        - `user_agent: optional string or null`

      - `FederatedActor object`

        An external identity asserted by a trusted provider — a cloud-provider
        gateway or a customer-registered federation issuer — acting without an
        Anthropic-provisioned account or service account.

        - `type: optional "federated_actor"`

          default: federated_actor

        - `provider: Aws or Azure or Gcp or Oidc`

          - `Aws object`

            Asserting party: the AWS account the organization is bound to.

            - `type: optional "aws"`

              default: aws

            - `account_id: string`

            - `signed_principal: string`

              The AWS-signed ARN of the IAM principal that requested the token.

          - `Azure object`

            Asserting party: the Azure subscription the organization is bound to.

            - `type: optional "azure"`

              default: azure

            - `subscription_id: string`

          - `Gcp object`

            Asserting party: the GCP project the organization is bound to.

            - `type: optional "gcp"`

              default: gcp

            - `project_number: string`

          - `Oidc object`

            Asserting party: a customer-registered OIDC federation issuer.

            - `type: optional "oidc"`

              default: oidc

            - `issuer: optional string or null`

              The federation issuer's URL. Null when the presented credential failed verification.

        - `ip_address: optional string or null`

        - `subject: optional string or null`

          The provider's verified identifier for the caller; its form depends on the provider.

        - `user_agent: optional string or null`

      - `AttestedDeviceActor object`

        An attested mobile device authenticated via Apple App Attest.

        - `type: optional "attested_device_actor"`

          default: attested_device_actor

        - `external_client_id: string`

        - `kid_hash: string`

        - `ip_address: optional string or null`

        - `user_agent: optional string or null`

    - `id: optional string`

      Unique identifier for the activity e.g. 'activity_abcd1234'

    - `created_at: optional string`

      When this activity occurred.

      format: date-time

    - `organization_id: optional string or null`

      Organization ID this activity is associated with

    - `organization_uuid: optional string or null`

      Organization UUID where the activity occurred. Null when the activity is not tied to an organization (for example, login and logout events or calls to the Compliance API).

  - `OrgSyncSynchronizedFilesDeleted object`

    Organization synchronized files were deleted.

    - `type: optional "org_sync_synchronized_files_deleted"`

      default: org_sync_synchronized_files_deleted

    - `actor: APIActor or UserActor or UnauthenticatedUserActor or 9 more`

      - `APIActor object`

        - `type: optional "api_actor"`

          default: api_actor

        - `api_key_id: string`

        - `ip_address: string`

        - `user_agent: string`

      - `UserActor object`

        - `type: optional "user_actor"`

          default: user_actor

        - `email_address: string`

          format: email

        - `ip_address: string`

        - `user_agent: string`

        - `user_id: string`

      - `UnauthenticatedUserActor object`

        - `type: optional "unauthenticated_user_actor"`

          default: unauthenticated_user_actor

        - `ip_address: string`

        - `user_agent: string`

        - `unauthenticated_email_address: optional string or null`

          format: email

      - `AnthropicActor object`

        - `type: optional "anthropic_actor"`

          default: anthropic_actor

        - `email_address: optional string or null`

          format: email

      - `SystemActor object`

        Automated background processing performed by Anthropic systems, acting
        without a user or customer credential.

        - `type: optional "system_actor"`

          default: system_actor

        - `service: optional string or null`

          Name of the automated process that performed the action, when known.

      - `AgentActor object`

        An agent acting under its own identity rather than a user's.

        - `type: optional "agent_actor"`

          default: agent_actor

        - `agent_id: string`

          The agent's ID, such as "cagt_01HX...".

      - `AdminAPIKeyActor object`

        - `type: optional "admin_api_key_actor"`

          default: admin_api_key_actor

        - `admin_api_key_id: string`

        - `ip_address: string`

        - `user_agent: string`

      - `ServiceAccountActor object`

        - `type: optional "service_account_actor"`

          default: service_account_actor

        - `ip_address: string`

        - `service_account_id: string`

        - `user_agent: string`

      - `ScimDirectorySyncActor object`

        - `type: optional "scim_directory_sync_actor"`

          default: scim_directory_sync_actor

        - `directory_id: string`

        - `workos_event_id: string`

        - `idp_connection_type: optional string or null`

      - `FederatedIdentityActor object`

        A federated external workload authenticated via a verified OIDC token.

        Carries the verified issuer, subject, and audience claims from the
        presented JWT.

        - `type: optional "federated_identity_actor"`

          default: federated_identity_actor

        - `issuer: string`

        - `subject: string`

        - `audience: optional array of string`

        - `ip_address: optional string or null`

        - `user_agent: optional string or null`

      - `FederatedActor object`

        An external identity asserted by a trusted provider — a cloud-provider
        gateway or a customer-registered federation issuer — acting without an
        Anthropic-provisioned account or service account.

        - `type: optional "federated_actor"`

          default: federated_actor

        - `provider: Aws or Azure or Gcp or Oidc`

          - `Aws object`

            Asserting party: the AWS account the organization is bound to.

            - `type: optional "aws"`

              default: aws

            - `account_id: string`

            - `signed_principal: string`

              The AWS-signed ARN of the IAM principal that requested the token.

          - `Azure object`

            Asserting party: the Azure subscription the organization is bound to.

            - `type: optional "azure"`

              default: azure

            - `subscription_id: string`

          - `Gcp object`

            Asserting party: the GCP project the organization is bound to.

            - `type: optional "gcp"`

              default: gcp

            - `project_number: string`

          - `Oidc object`

            Asserting party: a customer-registered OIDC federation issuer.

            - `type: optional "oidc"`

              default: oidc

            - `issuer: optional string or null`

              The federation issuer's URL. Null when the presented credential failed verification.

        - `ip_address: optional string or null`

        - `subject: optional string or null`

          The provider's verified identifier for the caller; its form depends on the provider.

        - `user_agent: optional string or null`

      - `AttestedDeviceActor object`

        An attested mobile device authenticated via Apple App Attest.

        - `type: optional "attested_device_actor"`

          default: attested_device_actor

        - `external_client_id: string`

        - `kid_hash: string`

        - `ip_address: optional string or null`

        - `user_agent: optional string or null`

    - `id: optional string`

      Unique identifier for the activity e.g. 'activity_abcd1234'

    - `created_at: optional string`

      When this activity occurred.

      format: date-time

    - `organization_id: optional string or null`

      Organization ID this activity is associated with

    - `organization_uuid: optional string or null`

      Organization UUID where the activity occurred. Null when the activity is not tied to an organization (for example, login and logout events or calls to the Compliance API).

  - `OrgTaintAdded object`

    A compliance marker (taint) was added to an organization, for example the marker that records its HIPAA configuration.

    - `type: optional "org_taint_added"`

      default: org_taint_added

    - `actor: APIActor or UserActor or UnauthenticatedUserActor or 9 more`

      - `APIActor object`

        - `type: optional "api_actor"`

          default: api_actor

        - `api_key_id: string`

        - `ip_address: string`

        - `user_agent: string`

      - `UserActor object`

        - `type: optional "user_actor"`

          default: user_actor

        - `email_address: string`

          format: email

        - `ip_address: string`

        - `user_agent: string`

        - `user_id: string`

      - `UnauthenticatedUserActor object`

        - `type: optional "unauthenticated_user_actor"`

          default: unauthenticated_user_actor

        - `ip_address: string`

        - `user_agent: string`

        - `unauthenticated_email_address: optional string or null`

          format: email

      - `AnthropicActor object`

        - `type: optional "anthropic_actor"`

          default: anthropic_actor

        - `email_address: optional string or null`

          format: email

      - `SystemActor object`

        Automated background processing performed by Anthropic systems, acting
        without a user or customer credential.

        - `type: optional "system_actor"`

          default: system_actor

        - `service: optional string or null`

          Name of the automated process that performed the action, when known.

      - `AgentActor object`

        An agent acting under its own identity rather than a user's.

        - `type: optional "agent_actor"`

          default: agent_actor

        - `agent_id: string`

          The agent's ID, such as "cagt_01HX...".

      - `AdminAPIKeyActor object`

        - `type: optional "admin_api_key_actor"`

          default: admin_api_key_actor

        - `admin_api_key_id: string`

        - `ip_address: string`

        - `user_agent: string`

      - `ServiceAccountActor object`

        - `type: optional "service_account_actor"`

          default: service_account_actor

        - `ip_address: string`

        - `service_account_id: string`

        - `user_agent: string`

      - `ScimDirectorySyncActor object`

        - `type: optional "scim_directory_sync_actor"`

          default: scim_directory_sync_actor

        - `directory_id: string`

        - `workos_event_id: string`

        - `idp_connection_type: optional string or null`

      - `FederatedIdentityActor object`

        A federated external workload authenticated via a verified OIDC token.

        Carries the verified issuer, subject, and audience claims from the
        presented JWT.

        - `type: optional "federated_identity_actor"`

          default: federated_identity_actor

        - `issuer: string`

        - `subject: string`

        - `audience: optional array of string`

        - `ip_address: optional string or null`

        - `user_agent: optional string or null`

      - `FederatedActor object`

        An external identity asserted by a trusted provider — a cloud-provider
        gateway or a customer-registered federation issuer — acting without an
        Anthropic-provisioned account or service account.

        - `type: optional "federated_actor"`

          default: federated_actor

        - `provider: Aws or Azure or Gcp or Oidc`

          - `Aws object`

            Asserting party: the AWS account the organization is bound to.

            - `type: optional "aws"`

              default: aws

            - `account_id: string`

            - `signed_principal: string`

              The AWS-signed ARN of the IAM principal that requested the token.

          - `Azure object`

            Asserting party: the Azure subscription the organization is bound to.

            - `type: optional "azure"`

              default: azure

            - `subscription_id: string`

          - `Gcp object`

            Asserting party: the GCP project the organization is bound to.

            - `type: optional "gcp"`

              default: gcp

            - `project_number: string`

          - `Oidc object`

            Asserting party: a customer-registered OIDC federation issuer.

            - `type: optional "oidc"`

              default: oidc

            - `issuer: optional string or null`

              The federation issuer's URL. Null when the presented credential failed verification.

        - `ip_address: optional string or null`

        - `subject: optional string or null`

          The provider's verified identifier for the caller; its form depends on the provider.

        - `user_agent: optional string or null`

      - `AttestedDeviceActor object`

        An attested mobile device authenticated via Apple App Attest.

        - `type: optional "attested_device_actor"`

          default: attested_device_actor

        - `external_client_id: string`

        - `kid_hash: string`

        - `ip_address: optional string or null`

        - `user_agent: optional string or null`

    - `id: optional string`

      Unique identifier for the activity e.g. 'activity_abcd1234'

    - `created_at: optional string`

      When this activity occurred.

      format: date-time

    - `organization_id: optional string or null`

      Organization ID this activity is associated with

    - `organization_uuid: optional string or null`

      Organization UUID where the activity occurred. Null when the activity is not tied to an organization (for example, login and logout events or calls to the Compliance API).

    - `taint: optional string or null`

      The marker that was added, for example the HIPAA marker.

    - `workspace_id: optional string or null`

      Tagged ID of the workspace the marker was applied to. Unset when applied at organization scope.

  - `OrgTaintRemoved object`

    A compliance marker (taint) was removed from an organization.

    - `type: optional "org_taint_removed"`

      default: org_taint_removed

    - `actor: APIActor or UserActor or UnauthenticatedUserActor or 9 more`

      - `APIActor object`

        - `type: optional "api_actor"`

          default: api_actor

        - `api_key_id: string`

        - `ip_address: string`

        - `user_agent: string`

      - `UserActor object`

        - `type: optional "user_actor"`

          default: user_actor

        - `email_address: string`

          format: email

        - `ip_address: string`

        - `user_agent: string`

        - `user_id: string`

      - `UnauthenticatedUserActor object`

        - `type: optional "unauthenticated_user_actor"`

          default: unauthenticated_user_actor

        - `ip_address: string`

        - `user_agent: string`

        - `unauthenticated_email_address: optional string or null`

          format: email

      - `AnthropicActor object`

        - `type: optional "anthropic_actor"`

          default: anthropic_actor

        - `email_address: optional string or null`

          format: email

      - `SystemActor object`

        Automated background processing performed by Anthropic systems, acting
        without a user or customer credential.

        - `type: optional "system_actor"`

          default: system_actor

        - `service: optional string or null`

          Name of the automated process that performed the action, when known.

      - `AgentActor object`

        An agent acting under its own identity rather than a user's.

        - `type: optional "agent_actor"`

          default: agent_actor

        - `agent_id: string`

          The agent's ID, such as "cagt_01HX...".

      - `AdminAPIKeyActor object`

        - `type: optional "admin_api_key_actor"`

          default: admin_api_key_actor

        - `admin_api_key_id: string`

        - `ip_address: string`

        - `user_agent: string`

      - `ServiceAccountActor object`

        - `type: optional "service_account_actor"`

          default: service_account_actor

        - `ip_address: string`

        - `service_account_id: string`

        - `user_agent: string`

      - `ScimDirectorySyncActor object`

        - `type: optional "scim_directory_sync_actor"`

          default: scim_directory_sync_actor

        - `directory_id: string`

        - `workos_event_id: string`

        - `idp_connection_type: optional string or null`

      - `FederatedIdentityActor object`

        A federated external workload authenticated via a verified OIDC token.

        Carries the verified issuer, subject, and audience claims from the
        presented JWT.

        - `type: optional "federated_identity_actor"`

          default: federated_identity_actor

        - `issuer: string`

        - `subject: string`

        - `audience: optional array of string`

        - `ip_address: optional string or null`

        - `user_agent: optional string or null`

      - `FederatedActor object`

        An external identity asserted by a trusted provider — a cloud-provider
        gateway or a customer-registered federation issuer — acting without an
        Anthropic-provisioned account or service account.

        - `type: optional "federated_actor"`

          default: federated_actor

        - `provider: Aws or Azure or Gcp or Oidc`

          - `Aws object`

            Asserting party: the AWS account the organization is bound to.

            - `type: optional "aws"`

              default: aws

            - `account_id: string`

            - `signed_principal: string`

              The AWS-signed ARN of the IAM principal that requested the token.

          - `Azure object`

            Asserting party: the Azure subscription the organization is bound to.

            - `type: optional "azure"`

              default: azure

            - `subscription_id: string`

          - `Gcp object`

            Asserting party: the GCP project the organization is bound to.

            - `type: optional "gcp"`

              default: gcp

            - `project_number: string`

          - `Oidc object`

            Asserting party: a customer-registered OIDC federation issuer.

            - `type: optional "oidc"`

              default: oidc

            - `issuer: optional string or null`

              The federation issuer's URL. Null when the presented credential failed verification.

        - `ip_address: optional string or null`

        - `subject: optional string or null`

          The provider's verified identifier for the caller; its form depends on the provider.

        - `user_agent: optional string or null`

      - `AttestedDeviceActor object`

        An attested mobile device authenticated via Apple App Attest.

        - `type: optional "attested_device_actor"`

          default: attested_device_actor

        - `external_client_id: string`

        - `kid_hash: string`

        - `ip_address: optional string or null`

        - `user_agent: optional string or null`

    - `id: optional string`

      Unique identifier for the activity e.g. 'activity_abcd1234'

    - `created_at: optional string`

      When this activity occurred.

      format: date-time

    - `organization_id: optional string or null`

      Organization ID this activity is associated with

    - `organization_uuid: optional string or null`

      Organization UUID where the activity occurred. Null when the activity is not tied to an organization (for example, login and logout events or calls to the Compliance API).

    - `taint: optional string or null`

      The marker that was removed, for example the HIPAA marker.

  - `OrgUserDeleted object`

    User was removed from organization.

    - `type: optional "org_user_deleted"`

      default: org_user_deleted

    - `actor: APIActor or UserActor or UnauthenticatedUserActor or 9 more`

      - `APIActor object`

        - `type: optional "api_actor"`

          default: api_actor

        - `api_key_id: string`

        - `ip_address: string`

        - `user_agent: string`

      - `UserActor object`

        - `type: optional "user_actor"`

          default: user_actor

        - `email_address: string`

          format: email

        - `ip_address: string`

        - `user_agent: string`

        - `user_id: string`

      - `UnauthenticatedUserActor object`

        - `type: optional "unauthenticated_user_actor"`

          default: unauthenticated_user_actor

        - `ip_address: string`

        - `user_agent: string`

        - `unauthenticated_email_address: optional string or null`

          format: email

      - `AnthropicActor object`

        - `type: optional "anthropic_actor"`

          default: anthropic_actor

        - `email_address: optional string or null`

          format: email

      - `SystemActor object`

        Automated background processing performed by Anthropic systems, acting
        without a user or customer credential.

        - `type: optional "system_actor"`

          default: system_actor

        - `service: optional string or null`

          Name of the automated process that performed the action, when known.

      - `AgentActor object`

        An agent acting under its own identity rather than a user's.

        - `type: optional "agent_actor"`

          default: agent_actor

        - `agent_id: string`

          The agent's ID, such as "cagt_01HX...".

      - `AdminAPIKeyActor object`

        - `type: optional "admin_api_key_actor"`

          default: admin_api_key_actor

        - `admin_api_key_id: string`

        - `ip_address: string`

        - `user_agent: string`

      - `ServiceAccountActor object`

        - `type: optional "service_account_actor"`

          default: service_account_actor

        - `ip_address: string`

        - `service_account_id: string`

        - `user_agent: string`

      - `ScimDirectorySyncActor object`

        - `type: optional "scim_directory_sync_actor"`

          default: scim_directory_sync_actor

        - `directory_id: string`

        - `workos_event_id: string`

        - `idp_connection_type: optional string or null`

      - `FederatedIdentityActor object`

        A federated external workload authenticated via a verified OIDC token.

        Carries the verified issuer, subject, and audience claims from the
        presented JWT.

        - `type: optional "federated_identity_actor"`

          default: federated_identity_actor

        - `issuer: string`

        - `subject: string`

        - `audience: optional array of string`

        - `ip_address: optional string or null`

        - `user_agent: optional string or null`

      - `FederatedActor object`

        An external identity asserted by a trusted provider — a cloud-provider
        gateway or a customer-registered federation issuer — acting without an
        Anthropic-provisioned account or service account.

        - `type: optional "federated_actor"`

          default: federated_actor

        - `provider: Aws or Azure or Gcp or Oidc`

          - `Aws object`

            Asserting party: the AWS account the organization is bound to.

            - `type: optional "aws"`

              default: aws

            - `account_id: string`

            - `signed_principal: string`

              The AWS-signed ARN of the IAM principal that requested the token.

          - `Azure object`

            Asserting party: the Azure subscription the organization is bound to.

            - `type: optional "azure"`

              default: azure

            - `subscription_id: string`

          - `Gcp object`

            Asserting party: the GCP project the organization is bound to.

            - `type: optional "gcp"`

              default: gcp

            - `project_number: string`

          - `Oidc object`

            Asserting party: a customer-registered OIDC federation issuer.

            - `type: optional "oidc"`

              default: oidc

            - `issuer: optional string or null`

              The federation issuer's URL. Null when the presented credential failed verification.

        - `ip_address: optional string or null`

        - `subject: optional string or null`

          The provider's verified identifier for the caller; its form depends on the provider.

        - `user_agent: optional string or null`

      - `AttestedDeviceActor object`

        An attested mobile device authenticated via Apple App Attest.

        - `type: optional "attested_device_actor"`

          default: attested_device_actor

        - `external_client_id: string`

        - `kid_hash: string`

        - `ip_address: optional string or null`

        - `user_agent: optional string or null`

    - `id: optional string`

      Unique identifier for the activity e.g. 'activity_abcd1234'

    - `created_at: optional string`

      When this activity occurred.

      format: date-time

    - `deleted_user_email: optional string or null`

      Email address of the member who was removed, when known.

    - `deleted_user_id: optional string or null`

      Tagged ID of the member who was removed from the organization, e.g. "user_01HX...".

    - `organization_id: optional string or null`

      Organization ID this activity is associated with

    - `organization_uuid: optional string or null`

      Organization UUID where the activity occurred. Null when the activity is not tied to an organization (for example, login and logout events or calls to the Compliance API).

  - `OrgUserInviteAccepted object`

    Organization user invite was accepted.

    - `type: optional "org_user_invite_accepted"`

      default: org_user_invite_accepted

    - `actor: APIActor or UserActor or UnauthenticatedUserActor or 9 more`

      - `APIActor object`

        - `type: optional "api_actor"`

          default: api_actor

        - `api_key_id: string`

        - `ip_address: string`

        - `user_agent: string`

      - `UserActor object`

        - `type: optional "user_actor"`

          default: user_actor

        - `email_address: string`

          format: email

        - `ip_address: string`

        - `user_agent: string`

        - `user_id: string`

      - `UnauthenticatedUserActor object`

        - `type: optional "unauthenticated_user_actor"`

          default: unauthenticated_user_actor

        - `ip_address: string`

        - `user_agent: string`

        - `unauthenticated_email_address: optional string or null`

          format: email

      - `AnthropicActor object`

        - `type: optional "anthropic_actor"`

          default: anthropic_actor

        - `email_address: optional string or null`

          format: email

      - `SystemActor object`

        Automated background processing performed by Anthropic systems, acting
        without a user or customer credential.

        - `type: optional "system_actor"`

          default: system_actor

        - `service: optional string or null`

          Name of the automated process that performed the action, when known.

      - `AgentActor object`

        An agent acting under its own identity rather than a user's.

        - `type: optional "agent_actor"`

          default: agent_actor

        - `agent_id: string`

          The agent's ID, such as "cagt_01HX...".

      - `AdminAPIKeyActor object`

        - `type: optional "admin_api_key_actor"`

          default: admin_api_key_actor

        - `admin_api_key_id: string`

        - `ip_address: string`

        - `user_agent: string`

      - `ServiceAccountActor object`

        - `type: optional "service_account_actor"`

          default: service_account_actor

        - `ip_address: string`

        - `service_account_id: string`

        - `user_agent: string`

      - `ScimDirectorySyncActor object`

        - `type: optional "scim_directory_sync_actor"`

          default: scim_directory_sync_actor

        - `directory_id: string`

        - `workos_event_id: string`

        - `idp_connection_type: optional string or null`

      - `FederatedIdentityActor object`

        A federated external workload authenticated via a verified OIDC token.

        Carries the verified issuer, subject, and audience claims from the
        presented JWT.

        - `type: optional "federated_identity_actor"`

          default: federated_identity_actor

        - `issuer: string`

        - `subject: string`

        - `audience: optional array of string`

        - `ip_address: optional string or null`

        - `user_agent: optional string or null`

      - `FederatedActor object`

        An external identity asserted by a trusted provider — a cloud-provider
        gateway or a customer-registered federation issuer — acting without an
        Anthropic-provisioned account or service account.

        - `type: optional "federated_actor"`

          default: federated_actor

        - `provider: Aws or Azure or Gcp or Oidc`

          - `Aws object`

            Asserting party: the AWS account the organization is bound to.

            - `type: optional "aws"`

              default: aws

            - `account_id: string`

            - `signed_principal: string`

              The AWS-signed ARN of the IAM principal that requested the token.

          - `Azure object`

            Asserting party: the Azure subscription the organization is bound to.

            - `type: optional "azure"`

              default: azure

            - `subscription_id: string`

          - `Gcp object`

            Asserting party: the GCP project the organization is bound to.

            - `type: optional "gcp"`

              default: gcp

            - `project_number: string`

          - `Oidc object`

            Asserting party: a customer-registered OIDC federation issuer.

            - `type: optional "oidc"`

              default: oidc

            - `issuer: optional string or null`

              The federation issuer's URL. Null when the presented credential failed verification.

        - `ip_address: optional string or null`

        - `subject: optional string or null`

          The provider's verified identifier for the caller; its form depends on the provider.

        - `user_agent: optional string or null`

      - `AttestedDeviceActor object`

        An attested mobile device authenticated via Apple App Attest.

        - `type: optional "attested_device_actor"`

          default: attested_device_actor

        - `external_client_id: string`

        - `kid_hash: string`

        - `ip_address: optional string or null`

        - `user_agent: optional string or null`

    - `id: optional string`

      Unique identifier for the activity e.g. 'activity_abcd1234'

    - `created_at: optional string`

      When this activity occurred.

      format: date-time

    - `invite_id: optional string or null`

      Tagged ID of the invite that was accepted.

    - `organization_id: optional string or null`

      Organization ID this activity is associated with

    - `organization_uuid: optional string or null`

      Organization UUID where the activity occurred. Null when the activity is not tied to an organization (for example, login and logout events or calls to the Compliance API).

    - `rbac_group_ids: optional array of string or null`

      RBAC group IDs the user was added to on acceptance, as confirmed by the group service (absent on rows written before this was recorded, and when the invite carried no groups)

  - `OrgUserInviteDeleted object`

    Organization user invite was deleted.

    - `type: optional "org_user_invite_deleted"`

      default: org_user_invite_deleted

    - `actor: APIActor or UserActor or UnauthenticatedUserActor or 9 more`

      - `APIActor object`

        - `type: optional "api_actor"`

          default: api_actor

        - `api_key_id: string`

        - `ip_address: string`

        - `user_agent: string`

      - `UserActor object`

        - `type: optional "user_actor"`

          default: user_actor

        - `email_address: string`

          format: email

        - `ip_address: string`

        - `user_agent: string`

        - `user_id: string`

      - `UnauthenticatedUserActor object`

        - `type: optional "unauthenticated_user_actor"`

          default: unauthenticated_user_actor

        - `ip_address: string`

        - `user_agent: string`

        - `unauthenticated_email_address: optional string or null`

          format: email

      - `AnthropicActor object`

        - `type: optional "anthropic_actor"`

          default: anthropic_actor

        - `email_address: optional string or null`

          format: email

      - `SystemActor object`

        Automated background processing performed by Anthropic systems, acting
        without a user or customer credential.

        - `type: optional "system_actor"`

          default: system_actor

        - `service: optional string or null`

          Name of the automated process that performed the action, when known.

      - `AgentActor object`

        An agent acting under its own identity rather than a user's.

        - `type: optional "agent_actor"`

          default: agent_actor

        - `agent_id: string`

          The agent's ID, such as "cagt_01HX...".

      - `AdminAPIKeyActor object`

        - `type: optional "admin_api_key_actor"`

          default: admin_api_key_actor

        - `admin_api_key_id: string`

        - `ip_address: string`

        - `user_agent: string`

      - `ServiceAccountActor object`

        - `type: optional "service_account_actor"`

          default: service_account_actor

        - `ip_address: string`

        - `service_account_id: string`

        - `user_agent: string`

      - `ScimDirectorySyncActor object`

        - `type: optional "scim_directory_sync_actor"`

          default: scim_directory_sync_actor

        - `directory_id: string`

        - `workos_event_id: string`

        - `idp_connection_type: optional string or null`

      - `FederatedIdentityActor object`

        A federated external workload authenticated via a verified OIDC token.

        Carries the verified issuer, subject, and audience claims from the
        presented JWT.

        - `type: optional "federated_identity_actor"`

          default: federated_identity_actor

        - `issuer: string`

        - `subject: string`

        - `audience: optional array of string`

        - `ip_address: optional string or null`

        - `user_agent: optional string or null`

      - `FederatedActor object`

        An external identity asserted by a trusted provider — a cloud-provider
        gateway or a customer-registered federation issuer — acting without an
        Anthropic-provisioned account or service account.

        - `type: optional "federated_actor"`

          default: federated_actor

        - `provider: Aws or Azure or Gcp or Oidc`

          - `Aws object`

            Asserting party: the AWS account the organization is bound to.

            - `type: optional "aws"`

              default: aws

            - `account_id: string`

            - `signed_principal: string`

              The AWS-signed ARN of the IAM principal that requested the token.

          - `Azure object`

            Asserting party: the Azure subscription the organization is bound to.

            - `type: optional "azure"`

              default: azure

            - `subscription_id: string`

          - `Gcp object`

            Asserting party: the GCP project the organization is bound to.

            - `type: optional "gcp"`

              default: gcp

            - `project_number: string`

          - `Oidc object`

            Asserting party: a customer-registered OIDC federation issuer.

            - `type: optional "oidc"`

              default: oidc

            - `issuer: optional string or null`

              The federation issuer's URL. Null when the presented credential failed verification.

        - `ip_address: optional string or null`

        - `subject: optional string or null`

          The provider's verified identifier for the caller; its form depends on the provider.

        - `user_agent: optional string or null`

      - `AttestedDeviceActor object`

        An attested mobile device authenticated via Apple App Attest.

        - `type: optional "attested_device_actor"`

          default: attested_device_actor

        - `external_client_id: string`

        - `kid_hash: string`

        - `ip_address: optional string or null`

        - `user_agent: optional string or null`

    - `id: optional string`

      Unique identifier for the activity e.g. 'activity_abcd1234'

    - `created_at: optional string`

      When this activity occurred.

      format: date-time

    - `invite_id: optional string or null`

      Tagged ID of the invite that was deleted.

    - `organization_id: optional string or null`

      Organization ID this activity is associated with

    - `organization_uuid: optional string or null`

      Organization UUID where the activity occurred. Null when the activity is not tied to an organization (for example, login and logout events or calls to the Compliance API).

  - `OrgUserInviteReSent object`

    Organization user invite was re-sent.

    - `type: optional "org_user_invite_re_sent"`

      default: org_user_invite_re_sent

    - `actor: APIActor or UserActor or UnauthenticatedUserActor or 9 more`

      - `APIActor object`

        - `type: optional "api_actor"`

          default: api_actor

        - `api_key_id: string`

        - `ip_address: string`

        - `user_agent: string`

      - `UserActor object`

        - `type: optional "user_actor"`

          default: user_actor

        - `email_address: string`

          format: email

        - `ip_address: string`

        - `user_agent: string`

        - `user_id: string`

      - `UnauthenticatedUserActor object`

        - `type: optional "unauthenticated_user_actor"`

          default: unauthenticated_user_actor

        - `ip_address: string`

        - `user_agent: string`

        - `unauthenticated_email_address: optional string or null`

          format: email

      - `AnthropicActor object`

        - `type: optional "anthropic_actor"`

          default: anthropic_actor

        - `email_address: optional string or null`

          format: email

      - `SystemActor object`

        Automated background processing performed by Anthropic systems, acting
        without a user or customer credential.

        - `type: optional "system_actor"`

          default: system_actor

        - `service: optional string or null`

          Name of the automated process that performed the action, when known.

      - `AgentActor object`

        An agent acting under its own identity rather than a user's.

        - `type: optional "agent_actor"`

          default: agent_actor

        - `agent_id: string`

          The agent's ID, such as "cagt_01HX...".

      - `AdminAPIKeyActor object`

        - `type: optional "admin_api_key_actor"`

          default: admin_api_key_actor

        - `admin_api_key_id: string`

        - `ip_address: string`

        - `user_agent: string`

      - `ServiceAccountActor object`

        - `type: optional "service_account_actor"`

          default: service_account_actor

        - `ip_address: string`

        - `service_account_id: string`

        - `user_agent: string`

      - `ScimDirectorySyncActor object`

        - `type: optional "scim_directory_sync_actor"`

          default: scim_directory_sync_actor

        - `directory_id: string`

        - `workos_event_id: string`

        - `idp_connection_type: optional string or null`

      - `FederatedIdentityActor object`

        A federated external workload authenticated via a verified OIDC token.

        Carries the verified issuer, subject, and audience claims from the
        presented JWT.

        - `type: optional "federated_identity_actor"`

          default: federated_identity_actor

        - `issuer: string`

        - `subject: string`

        - `audience: optional array of string`

        - `ip_address: optional string or null`

        - `user_agent: optional string or null`

      - `FederatedActor object`

        An external identity asserted by a trusted provider — a cloud-provider
        gateway or a customer-registered federation issuer — acting without an
        Anthropic-provisioned account or service account.

        - `type: optional "federated_actor"`

          default: federated_actor

        - `provider: Aws or Azure or Gcp or Oidc`

          - `Aws object`

            Asserting party: the AWS account the organization is bound to.

            - `type: optional "aws"`

              default: aws

            - `account_id: string`

            - `signed_principal: string`

              The AWS-signed ARN of the IAM principal that requested the token.

          - `Azure object`

            Asserting party: the Azure subscription the organization is bound to.

            - `type: optional "azure"`

              default: azure

            - `subscription_id: string`

          - `Gcp object`

            Asserting party: the GCP project the organization is bound to.

            - `type: optional "gcp"`

              default: gcp

            - `project_number: string`

          - `Oidc object`

            Asserting party: a customer-registered OIDC federation issuer.

            - `type: optional "oidc"`

              default: oidc

            - `issuer: optional string or null`

              The federation issuer's URL. Null when the presented credential failed verification.

        - `ip_address: optional string or null`

        - `subject: optional string or null`

          The provider's verified identifier for the caller; its form depends on the provider.

        - `user_agent: optional string or null`

      - `AttestedDeviceActor object`

        An attested mobile device authenticated via Apple App Attest.

        - `type: optional "attested_device_actor"`

          default: attested_device_actor

        - `external_client_id: string`

        - `kid_hash: string`

        - `ip_address: optional string or null`

        - `user_agent: optional string or null`

    - `id: optional string`

      Unique identifier for the activity e.g. 'activity_abcd1234'

    - `created_at: optional string`

      When this activity occurred.

      format: date-time

    - `invited_email: optional string or null`

      Email address the invite was re-sent to.

    - `invited_role: optional string or null`

      Role the invited user will receive on joining

    - `invited_seat_tier: optional string or null`

      Seat tier the invited user will receive on joining

    - `organization_id: optional string or null`

      Organization ID this activity is associated with

    - `organization_uuid: optional string or null`

      Organization UUID where the activity occurred. Null when the activity is not tied to an organization (for example, login and logout events or calls to the Compliance API).

  - `OrgUserInviteRejected object`

    Organization user invite was rejected.

    - `type: optional "org_user_invite_rejected"`

      default: org_user_invite_rejected

    - `actor: APIActor or UserActor or UnauthenticatedUserActor or 9 more`

      - `APIActor object`

        - `type: optional "api_actor"`

          default: api_actor

        - `api_key_id: string`

        - `ip_address: string`

        - `user_agent: string`

      - `UserActor object`

        - `type: optional "user_actor"`

          default: user_actor

        - `email_address: string`

          format: email

        - `ip_address: string`

        - `user_agent: string`

        - `user_id: string`

      - `UnauthenticatedUserActor object`

        - `type: optional "unauthenticated_user_actor"`

          default: unauthenticated_user_actor

        - `ip_address: string`

        - `user_agent: string`

        - `unauthenticated_email_address: optional string or null`

          format: email

      - `AnthropicActor object`

        - `type: optional "anthropic_actor"`

          default: anthropic_actor

        - `email_address: optional string or null`

          format: email

      - `SystemActor object`

        Automated background processing performed by Anthropic systems, acting
        without a user or customer credential.

        - `type: optional "system_actor"`

          default: system_actor

        - `service: optional string or null`

          Name of the automated process that performed the action, when known.

      - `AgentActor object`

        An agent acting under its own identity rather than a user's.

        - `type: optional "agent_actor"`

          default: agent_actor

        - `agent_id: string`

          The agent's ID, such as "cagt_01HX...".

      - `AdminAPIKeyActor object`

        - `type: optional "admin_api_key_actor"`

          default: admin_api_key_actor

        - `admin_api_key_id: string`

        - `ip_address: string`

        - `user_agent: string`

      - `ServiceAccountActor object`

        - `type: optional "service_account_actor"`

          default: service_account_actor

        - `ip_address: string`

        - `service_account_id: string`

        - `user_agent: string`

      - `ScimDirectorySyncActor object`

        - `type: optional "scim_directory_sync_actor"`

          default: scim_directory_sync_actor

        - `directory_id: string`

        - `workos_event_id: string`

        - `idp_connection_type: optional string or null`

      - `FederatedIdentityActor object`

        A federated external workload authenticated via a verified OIDC token.

        Carries the verified issuer, subject, and audience claims from the
        presented JWT.

        - `type: optional "federated_identity_actor"`

          default: federated_identity_actor

        - `issuer: string`

        - `subject: string`

        - `audience: optional array of string`

        - `ip_address: optional string or null`

        - `user_agent: optional string or null`

      - `FederatedActor object`

        An external identity asserted by a trusted provider — a cloud-provider
        gateway or a customer-registered federation issuer — acting without an
        Anthropic-provisioned account or service account.

        - `type: optional "federated_actor"`

          default: federated_actor

        - `provider: Aws or Azure or Gcp or Oidc`

          - `Aws object`

            Asserting party: the AWS account the organization is bound to.

            - `type: optional "aws"`

              default: aws

            - `account_id: string`

            - `signed_principal: string`

              The AWS-signed ARN of the IAM principal that requested the token.

          - `Azure object`

            Asserting party: the Azure subscription the organization is bound to.

            - `type: optional "azure"`

              default: azure

            - `subscription_id: string`

          - `Gcp object`

            Asserting party: the GCP project the organization is bound to.

            - `type: optional "gcp"`

              default: gcp

            - `project_number: string`

          - `Oidc object`

            Asserting party: a customer-registered OIDC federation issuer.

            - `type: optional "oidc"`

              default: oidc

            - `issuer: optional string or null`

              The federation issuer's URL. Null when the presented credential failed verification.

        - `ip_address: optional string or null`

        - `subject: optional string or null`

          The provider's verified identifier for the caller; its form depends on the provider.

        - `user_agent: optional string or null`

      - `AttestedDeviceActor object`

        An attested mobile device authenticated via Apple App Attest.

        - `type: optional "attested_device_actor"`

          default: attested_device_actor

        - `external_client_id: string`

        - `kid_hash: string`

        - `ip_address: optional string or null`

        - `user_agent: optional string or null`

    - `id: optional string`

      Unique identifier for the activity e.g. 'activity_abcd1234'

    - `created_at: optional string`

      When this activity occurred.

      format: date-time

    - `invite_id: optional string or null`

      Tagged ID of the invite that was rejected.

    - `organization_id: optional string or null`

      Organization ID this activity is associated with

    - `organization_uuid: optional string or null`

      Organization UUID where the activity occurred. Null when the activity is not tied to an organization (for example, login and logout events or calls to the Compliance API).

  - `OrgUserInviteSent object`

    Organization user invite was sent.

    - `type: optional "org_user_invite_sent"`

      default: org_user_invite_sent

    - `actor: APIActor or UserActor or UnauthenticatedUserActor or 9 more`

      - `APIActor object`

        - `type: optional "api_actor"`

          default: api_actor

        - `api_key_id: string`

        - `ip_address: string`

        - `user_agent: string`

      - `UserActor object`

        - `type: optional "user_actor"`

          default: user_actor

        - `email_address: string`

          format: email

        - `ip_address: string`

        - `user_agent: string`

        - `user_id: string`

      - `UnauthenticatedUserActor object`

        - `type: optional "unauthenticated_user_actor"`

          default: unauthenticated_user_actor

        - `ip_address: string`

        - `user_agent: string`

        - `unauthenticated_email_address: optional string or null`

          format: email

      - `AnthropicActor object`

        - `type: optional "anthropic_actor"`

          default: anthropic_actor

        - `email_address: optional string or null`

          format: email

      - `SystemActor object`

        Automated background processing performed by Anthropic systems, acting
        without a user or customer credential.

        - `type: optional "system_actor"`

          default: system_actor

        - `service: optional string or null`

          Name of the automated process that performed the action, when known.

      - `AgentActor object`

        An agent acting under its own identity rather than a user's.

        - `type: optional "agent_actor"`

          default: agent_actor

        - `agent_id: string`

          The agent's ID, such as "cagt_01HX...".

      - `AdminAPIKeyActor object`

        - `type: optional "admin_api_key_actor"`

          default: admin_api_key_actor

        - `admin_api_key_id: string`

        - `ip_address: string`

        - `user_agent: string`

      - `ServiceAccountActor object`

        - `type: optional "service_account_actor"`

          default: service_account_actor

        - `ip_address: string`

        - `service_account_id: string`

        - `user_agent: string`

      - `ScimDirectorySyncActor object`

        - `type: optional "scim_directory_sync_actor"`

          default: scim_directory_sync_actor

        - `directory_id: string`

        - `workos_event_id: string`

        - `idp_connection_type: optional string or null`

      - `FederatedIdentityActor object`

        A federated external workload authenticated via a verified OIDC token.

        Carries the verified issuer, subject, and audience claims from the
        presented JWT.

        - `type: optional "federated_identity_actor"`

          default: federated_identity_actor

        - `issuer: string`

        - `subject: string`

        - `audience: optional array of string`

        - `ip_address: optional string or null`

        - `user_agent: optional string or null`

      - `FederatedActor object`

        An external identity asserted by a trusted provider — a cloud-provider
        gateway or a customer-registered federation issuer — acting without an
        Anthropic-provisioned account or service account.

        - `type: optional "federated_actor"`

          default: federated_actor

        - `provider: Aws or Azure or Gcp or Oidc`

          - `Aws object`

            Asserting party: the AWS account the organization is bound to.

            - `type: optional "aws"`

              default: aws

            - `account_id: string`

            - `signed_principal: string`

              The AWS-signed ARN of the IAM principal that requested the token.

          - `Azure object`

            Asserting party: the Azure subscription the organization is bound to.

            - `type: optional "azure"`

              default: azure

            - `subscription_id: string`

          - `Gcp object`

            Asserting party: the GCP project the organization is bound to.

            - `type: optional "gcp"`

              default: gcp

            - `project_number: string`

          - `Oidc object`

            Asserting party: a customer-registered OIDC federation issuer.

            - `type: optional "oidc"`

              default: oidc

            - `issuer: optional string or null`

              The federation issuer's URL. Null when the presented credential failed verification.

        - `ip_address: optional string or null`

        - `subject: optional string or null`

          The provider's verified identifier for the caller; its form depends on the provider.

        - `user_agent: optional string or null`

      - `AttestedDeviceActor object`

        An attested mobile device authenticated via Apple App Attest.

        - `type: optional "attested_device_actor"`

          default: attested_device_actor

        - `external_client_id: string`

        - `kid_hash: string`

        - `ip_address: optional string or null`

        - `user_agent: optional string or null`

    - `id: optional string`

      Unique identifier for the activity e.g. 'activity_abcd1234'

    - `created_at: optional string`

      When this activity occurred.

      format: date-time

    - `invited_email: optional string or null`

      Email address the invite was sent to.

    - `invited_rbac_group_ids: optional array of string or null`

      RBAC group IDs the invited user will be added to on joining

    - `invited_role: optional string or null`

      Role the invited user will receive on joining.

    - `invited_seat_tier: optional string or null`

      Seat tier the invited user will receive on joining

    - `organization_id: optional string or null`

      Organization ID this activity is associated with

    - `organization_uuid: optional string or null`

      Organization UUID where the activity occurred. Null when the activity is not tied to an organization (for example, login and logout events or calls to the Compliance API).

  - `OrgUserLeft object`

    User removed themselves from organization.

    - `type: optional "org_user_left"`

      default: org_user_left

    - `actor: APIActor or UserActor or UnauthenticatedUserActor or 9 more`

      - `APIActor object`

        - `type: optional "api_actor"`

          default: api_actor

        - `api_key_id: string`

        - `ip_address: string`

        - `user_agent: string`

      - `UserActor object`

        - `type: optional "user_actor"`

          default: user_actor

        - `email_address: string`

          format: email

        - `ip_address: string`

        - `user_agent: string`

        - `user_id: string`

      - `UnauthenticatedUserActor object`

        - `type: optional "unauthenticated_user_actor"`

          default: unauthenticated_user_actor

        - `ip_address: string`

        - `user_agent: string`

        - `unauthenticated_email_address: optional string or null`

          format: email

      - `AnthropicActor object`

        - `type: optional "anthropic_actor"`

          default: anthropic_actor

        - `email_address: optional string or null`

          format: email

      - `SystemActor object`

        Automated background processing performed by Anthropic systems, acting
        without a user or customer credential.

        - `type: optional "system_actor"`

          default: system_actor

        - `service: optional string or null`

          Name of the automated process that performed the action, when known.

      - `AgentActor object`

        An agent acting under its own identity rather than a user's.

        - `type: optional "agent_actor"`

          default: agent_actor

        - `agent_id: string`

          The agent's ID, such as "cagt_01HX...".

      - `AdminAPIKeyActor object`

        - `type: optional "admin_api_key_actor"`

          default: admin_api_key_actor

        - `admin_api_key_id: string`

        - `ip_address: string`

        - `user_agent: string`

      - `ServiceAccountActor object`

        - `type: optional "service_account_actor"`

          default: service_account_actor

        - `ip_address: string`

        - `service_account_id: string`

        - `user_agent: string`

      - `ScimDirectorySyncActor object`

        - `type: optional "scim_directory_sync_actor"`

          default: scim_directory_sync_actor

        - `directory_id: string`

        - `workos_event_id: string`

        - `idp_connection_type: optional string or null`

      - `FederatedIdentityActor object`

        A federated external workload authenticated via a verified OIDC token.

        Carries the verified issuer, subject, and audience claims from the
        presented JWT.

        - `type: optional "federated_identity_actor"`

          default: federated_identity_actor

        - `issuer: string`

        - `subject: string`

        - `audience: optional array of string`

        - `ip_address: optional string or null`

        - `user_agent: optional string or null`

      - `FederatedActor object`

        An external identity asserted by a trusted provider — a cloud-provider
        gateway or a customer-registered federation issuer — acting without an
        Anthropic-provisioned account or service account.

        - `type: optional "federated_actor"`

          default: federated_actor

        - `provider: Aws or Azure or Gcp or Oidc`

          - `Aws object`

            Asserting party: the AWS account the organization is bound to.

            - `type: optional "aws"`

              default: aws

            - `account_id: string`

            - `signed_principal: string`

              The AWS-signed ARN of the IAM principal that requested the token.

          - `Azure object`

            Asserting party: the Azure subscription the organization is bound to.

            - `type: optional "azure"`

              default: azure

            - `subscription_id: string`

          - `Gcp object`

            Asserting party: the GCP project the organization is bound to.

            - `type: optional "gcp"`

              default: gcp

            - `project_number: string`

          - `Oidc object`

            Asserting party: a customer-registered OIDC federation issuer.

            - `type: optional "oidc"`

              default: oidc

            - `issuer: optional string or null`

              The federation issuer's URL. Null when the presented credential failed verification.

        - `ip_address: optional string or null`

        - `subject: optional string or null`

          The provider's verified identifier for the caller; its form depends on the provider.

        - `user_agent: optional string or null`

      - `AttestedDeviceActor object`

        An attested mobile device authenticated via Apple App Attest.

        - `type: optional "attested_device_actor"`

          default: attested_device_actor

        - `external_client_id: string`

        - `kid_hash: string`

        - `ip_address: optional string or null`

        - `user_agent: optional string or null`

    - `id: optional string`

      Unique identifier for the activity e.g. 'activity_abcd1234'

    - `created_at: optional string`

      When this activity occurred.

      format: date-time

    - `organization_id: optional string or null`

      Organization ID this activity is associated with

    - `organization_uuid: optional string or null`

      Organization UUID where the activity occurred. Null when the activity is not tied to an organization (for example, login and logout events or calls to the Compliance API).

    - `previous_role: optional string or null`

      The role the member held in the organization before leaving, e.g. "user" or "admin".

  - `OrgUserSharesRetained object`

    A member left or was removed from the organization while projects, skills, plugins, or chats they had shared were still shared, and those shares were kept.

    - `type: optional "org_user_shares_retained"`

      default: org_user_shares_retained

    - `actor: APIActor or UserActor or UnauthenticatedUserActor or 9 more`

      - `APIActor object`

        - `type: optional "api_actor"`

          default: api_actor

        - `api_key_id: string`

        - `ip_address: string`

        - `user_agent: string`

      - `UserActor object`

        - `type: optional "user_actor"`

          default: user_actor

        - `email_address: string`

          format: email

        - `ip_address: string`

        - `user_agent: string`

        - `user_id: string`

      - `UnauthenticatedUserActor object`

        - `type: optional "unauthenticated_user_actor"`

          default: unauthenticated_user_actor

        - `ip_address: string`

        - `user_agent: string`

        - `unauthenticated_email_address: optional string or null`

          format: email

      - `AnthropicActor object`

        - `type: optional "anthropic_actor"`

          default: anthropic_actor

        - `email_address: optional string or null`

          format: email

      - `SystemActor object`

        Automated background processing performed by Anthropic systems, acting
        without a user or customer credential.

        - `type: optional "system_actor"`

          default: system_actor

        - `service: optional string or null`

          Name of the automated process that performed the action, when known.

      - `AgentActor object`

        An agent acting under its own identity rather than a user's.

        - `type: optional "agent_actor"`

          default: agent_actor

        - `agent_id: string`

          The agent's ID, such as "cagt_01HX...".

      - `AdminAPIKeyActor object`

        - `type: optional "admin_api_key_actor"`

          default: admin_api_key_actor

        - `admin_api_key_id: string`

        - `ip_address: string`

        - `user_agent: string`

      - `ServiceAccountActor object`

        - `type: optional "service_account_actor"`

          default: service_account_actor

        - `ip_address: string`

        - `service_account_id: string`

        - `user_agent: string`

      - `ScimDirectorySyncActor object`

        - `type: optional "scim_directory_sync_actor"`

          default: scim_directory_sync_actor

        - `directory_id: string`

        - `workos_event_id: string`

        - `idp_connection_type: optional string or null`

      - `FederatedIdentityActor object`

        A federated external workload authenticated via a verified OIDC token.

        Carries the verified issuer, subject, and audience claims from the
        presented JWT.

        - `type: optional "federated_identity_actor"`

          default: federated_identity_actor

        - `issuer: string`

        - `subject: string`

        - `audience: optional array of string`

        - `ip_address: optional string or null`

        - `user_agent: optional string or null`

      - `FederatedActor object`

        An external identity asserted by a trusted provider — a cloud-provider
        gateway or a customer-registered federation issuer — acting without an
        Anthropic-provisioned account or service account.

        - `type: optional "federated_actor"`

          default: federated_actor

        - `provider: Aws or Azure or Gcp or Oidc`

          - `Aws object`

            Asserting party: the AWS account the organization is bound to.

            - `type: optional "aws"`

              default: aws

            - `account_id: string`

            - `signed_principal: string`

              The AWS-signed ARN of the IAM principal that requested the token.

          - `Azure object`

            Asserting party: the Azure subscription the organization is bound to.

            - `type: optional "azure"`

              default: azure

            - `subscription_id: string`

          - `Gcp object`

            Asserting party: the GCP project the organization is bound to.

            - `type: optional "gcp"`

              default: gcp

            - `project_number: string`

          - `Oidc object`

            Asserting party: a customer-registered OIDC federation issuer.

            - `type: optional "oidc"`

              default: oidc

            - `issuer: optional string or null`

              The federation issuer's URL. Null when the presented credential failed verification.

        - `ip_address: optional string or null`

        - `subject: optional string or null`

          The provider's verified identifier for the caller; its form depends on the provider.

        - `user_agent: optional string or null`

      - `AttestedDeviceActor object`

        An attested mobile device authenticated via Apple App Attest.

        - `type: optional "attested_device_actor"`

          default: attested_device_actor

        - `external_client_id: string`

        - `kid_hash: string`

        - `ip_address: optional string or null`

        - `user_agent: optional string or null`

    - `resource_count: number`

      Number of distinct resources the member had shared that are still shared, counted up to a fixed limit, so a lower bound when `truncated` is true; it can exceed the number of IDs listed below.

    - `share_count: number`

      Number of shares kept across those resources (one per audience a resource is shared with), counted up to the same limit, so a lower bound when `truncated` is true.

    - `truncated: boolean`

      True when the ID lists do not include every still-shared resource or the counts stopped at their limit.

    - `user_id: string`

      Tagged ID of the member who left or was removed.

    - `id: optional string`

      Unique identifier for the activity e.g. 'activity_abcd1234'

    - `claude_chat_ids: optional array of string`

      Tagged IDs of chats among those resources.

    - `claude_project_ids: optional array of string`

      Tagged IDs of projects among those resources; the four ID lists hold at most the first 50 resources between them.

    - `created_at: optional string`

      When this activity occurred.

      format: date-time

    - `organization_id: optional string or null`

      Organization ID this activity is associated with

    - `organization_uuid: optional string or null`

      Organization UUID where the activity occurred. Null when the activity is not tied to an organization (for example, login and logout events or calls to the Compliance API).

    - `plugin_ids: optional array of string`

      Tagged IDs of plugins among those resources.

    - `skill_ids: optional array of string`

      Tagged IDs of skills among those resources.

  - `OrgUserTrustedDevicesRevoked object`

    An organization admin revoked a member's trusted devices and signed the member out of all active sessions.

    - `type: optional "org_user_trusted_devices_revoked"`

      default: org_user_trusted_devices_revoked

    - `actor: APIActor or UserActor or UnauthenticatedUserActor or 9 more`

      - `APIActor object`

        - `type: optional "api_actor"`

          default: api_actor

        - `api_key_id: string`

        - `ip_address: string`

        - `user_agent: string`

      - `UserActor object`

        - `type: optional "user_actor"`

          default: user_actor

        - `email_address: string`

          format: email

        - `ip_address: string`

        - `user_agent: string`

        - `user_id: string`

      - `UnauthenticatedUserActor object`

        - `type: optional "unauthenticated_user_actor"`

          default: unauthenticated_user_actor

        - `ip_address: string`

        - `user_agent: string`

        - `unauthenticated_email_address: optional string or null`

          format: email

      - `AnthropicActor object`

        - `type: optional "anthropic_actor"`

          default: anthropic_actor

        - `email_address: optional string or null`

          format: email

      - `SystemActor object`

        Automated background processing performed by Anthropic systems, acting
        without a user or customer credential.

        - `type: optional "system_actor"`

          default: system_actor

        - `service: optional string or null`

          Name of the automated process that performed the action, when known.

      - `AgentActor object`

        An agent acting under its own identity rather than a user's.

        - `type: optional "agent_actor"`

          default: agent_actor

        - `agent_id: string`

          The agent's ID, such as "cagt_01HX...".

      - `AdminAPIKeyActor object`

        - `type: optional "admin_api_key_actor"`

          default: admin_api_key_actor

        - `admin_api_key_id: string`

        - `ip_address: string`

        - `user_agent: string`

      - `ServiceAccountActor object`

        - `type: optional "service_account_actor"`

          default: service_account_actor

        - `ip_address: string`

        - `service_account_id: string`

        - `user_agent: string`

      - `ScimDirectorySyncActor object`

        - `type: optional "scim_directory_sync_actor"`

          default: scim_directory_sync_actor

        - `directory_id: string`

        - `workos_event_id: string`

        - `idp_connection_type: optional string or null`

      - `FederatedIdentityActor object`

        A federated external workload authenticated via a verified OIDC token.

        Carries the verified issuer, subject, and audience claims from the
        presented JWT.

        - `type: optional "federated_identity_actor"`

          default: federated_identity_actor

        - `issuer: string`

        - `subject: string`

        - `audience: optional array of string`

        - `ip_address: optional string or null`

        - `user_agent: optional string or null`

      - `FederatedActor object`

        An external identity asserted by a trusted provider — a cloud-provider
        gateway or a customer-registered federation issuer — acting without an
        Anthropic-provisioned account or service account.

        - `type: optional "federated_actor"`

          default: federated_actor

        - `provider: Aws or Azure or Gcp or Oidc`

          - `Aws object`

            Asserting party: the AWS account the organization is bound to.

            - `type: optional "aws"`

              default: aws

            - `account_id: string`

            - `signed_principal: string`

              The AWS-signed ARN of the IAM principal that requested the token.

          - `Azure object`

            Asserting party: the Azure subscription the organization is bound to.

            - `type: optional "azure"`

              default: azure

            - `subscription_id: string`

          - `Gcp object`

            Asserting party: the GCP project the organization is bound to.

            - `type: optional "gcp"`

              default: gcp

            - `project_number: string`

          - `Oidc object`

            Asserting party: a customer-registered OIDC federation issuer.

            - `type: optional "oidc"`

              default: oidc

            - `issuer: optional string or null`

              The federation issuer's URL. Null when the presented credential failed verification.

        - `ip_address: optional string or null`

        - `subject: optional string or null`

          The provider's verified identifier for the caller; its form depends on the provider.

        - `user_agent: optional string or null`

      - `AttestedDeviceActor object`

        An attested mobile device authenticated via Apple App Attest.

        - `type: optional "attested_device_actor"`

          default: attested_device_actor

        - `external_client_id: string`

        - `kid_hash: string`

        - `ip_address: optional string or null`

        - `user_agent: optional string or null`

    - `completed: boolean`

      Whether the operation completed fully. False records an attempt that revoked the counted credentials but failed before finishing.

    - `devices_revoked_count: number`

      Number of trusted devices revoked

    - `sessions_revoked_count: number`

      Number of active sessions the member was signed out of

    - `user_id: string`

      Tagged ID of the member whose trusted devices were revoked

    - `id: optional string`

      Unique identifier for the activity e.g. 'activity_abcd1234'

    - `created_at: optional string`

      When this activity occurred.

      format: date-time

    - `organization_id: optional string or null`

      Organization ID this activity is associated with

    - `organization_uuid: optional string or null`

      Organization UUID where the activity occurred. Null when the activity is not tied to an organization (for example, login and logout events or calls to the Compliance API).

  - `OrgUserViewed object`

    An organization user was viewed.

    - `type: optional "org_user_viewed"`

      default: org_user_viewed

    - `actor: APIActor or UserActor or UnauthenticatedUserActor or 9 more`

      - `APIActor object`

        - `type: optional "api_actor"`

          default: api_actor

        - `api_key_id: string`

        - `ip_address: string`

        - `user_agent: string`

      - `UserActor object`

        - `type: optional "user_actor"`

          default: user_actor

        - `email_address: string`

          format: email

        - `ip_address: string`

        - `user_agent: string`

        - `user_id: string`

      - `UnauthenticatedUserActor object`

        - `type: optional "unauthenticated_user_actor"`

          default: unauthenticated_user_actor

        - `ip_address: string`

        - `user_agent: string`

        - `unauthenticated_email_address: optional string or null`

          format: email

      - `AnthropicActor object`

        - `type: optional "anthropic_actor"`

          default: anthropic_actor

        - `email_address: optional string or null`

          format: email

      - `SystemActor object`

        Automated background processing performed by Anthropic systems, acting
        without a user or customer credential.

        - `type: optional "system_actor"`

          default: system_actor

        - `service: optional string or null`

          Name of the automated process that performed the action, when known.

      - `AgentActor object`

        An agent acting under its own identity rather than a user's.

        - `type: optional "agent_actor"`

          default: agent_actor

        - `agent_id: string`

          The agent's ID, such as "cagt_01HX...".

      - `AdminAPIKeyActor object`

        - `type: optional "admin_api_key_actor"`

          default: admin_api_key_actor

        - `admin_api_key_id: string`

        - `ip_address: string`

        - `user_agent: string`

      - `ServiceAccountActor object`

        - `type: optional "service_account_actor"`

          default: service_account_actor

        - `ip_address: string`

        - `service_account_id: string`

        - `user_agent: string`

      - `ScimDirectorySyncActor object`

        - `type: optional "scim_directory_sync_actor"`

          default: scim_directory_sync_actor

        - `directory_id: string`

        - `workos_event_id: string`

        - `idp_connection_type: optional string or null`

      - `FederatedIdentityActor object`

        A federated external workload authenticated via a verified OIDC token.

        Carries the verified issuer, subject, and audience claims from the
        presented JWT.

        - `type: optional "federated_identity_actor"`

          default: federated_identity_actor

        - `issuer: string`

        - `subject: string`

        - `audience: optional array of string`

        - `ip_address: optional string or null`

        - `user_agent: optional string or null`

      - `FederatedActor object`

        An external identity asserted by a trusted provider — a cloud-provider
        gateway or a customer-registered federation issuer — acting without an
        Anthropic-provisioned account or service account.

        - `type: optional "federated_actor"`

          default: federated_actor

        - `provider: Aws or Azure or Gcp or Oidc`

          - `Aws object`

            Asserting party: the AWS account the organization is bound to.

            - `type: optional "aws"`

              default: aws

            - `account_id: string`

            - `signed_principal: string`

              The AWS-signed ARN of the IAM principal that requested the token.

          - `Azure object`

            Asserting party: the Azure subscription the organization is bound to.

            - `type: optional "azure"`

              default: azure

            - `subscription_id: string`

          - `Gcp object`

            Asserting party: the GCP project the organization is bound to.

            - `type: optional "gcp"`

              default: gcp

            - `project_number: string`

          - `Oidc object`

            Asserting party: a customer-registered OIDC federation issuer.

            - `type: optional "oidc"`

              default: oidc

            - `issuer: optional string or null`

              The federation issuer's URL. Null when the presented credential failed verification.

        - `ip_address: optional string or null`

        - `subject: optional string or null`

          The provider's verified identifier for the caller; its form depends on the provider.

        - `user_agent: optional string or null`

      - `AttestedDeviceActor object`

        An attested mobile device authenticated via Apple App Attest.

        - `type: optional "attested_device_actor"`

          default: attested_device_actor

        - `external_client_id: string`

        - `kid_hash: string`

        - `ip_address: optional string or null`

        - `user_agent: optional string or null`

    - `user_id: string`

      Tagged ID of the viewed user

    - `id: optional string`

      Unique identifier for the activity e.g. 'activity_abcd1234'

    - `created_at: optional string`

      When this activity occurred.

      format: date-time

    - `organization_id: optional string or null`

      Organization ID this activity is associated with

    - `organization_uuid: optional string or null`

      Organization UUID where the activity occurred. Null when the activity is not tied to an organization (for example, login and logout events or calls to the Compliance API).

  - `OrgUsersListed object`

    Organization users were listed.

    - `type: optional "org_users_listed"`

      default: org_users_listed

    - `actor: APIActor or UserActor or UnauthenticatedUserActor or 9 more`

      - `APIActor object`

        - `type: optional "api_actor"`

          default: api_actor

        - `api_key_id: string`

        - `ip_address: string`

        - `user_agent: string`

      - `UserActor object`

        - `type: optional "user_actor"`

          default: user_actor

        - `email_address: string`

          format: email

        - `ip_address: string`

        - `user_agent: string`

        - `user_id: string`

      - `UnauthenticatedUserActor object`

        - `type: optional "unauthenticated_user_actor"`

          default: unauthenticated_user_actor

        - `ip_address: string`

        - `user_agent: string`

        - `unauthenticated_email_address: optional string or null`

          format: email

      - `AnthropicActor object`

        - `type: optional "anthropic_actor"`

          default: anthropic_actor

        - `email_address: optional string or null`

          format: email

      - `SystemActor object`

        Automated background processing performed by Anthropic systems, acting
        without a user or customer credential.

        - `type: optional "system_actor"`

          default: system_actor

        - `service: optional string or null`

          Name of the automated process that performed the action, when known.

      - `AgentActor object`

        An agent acting under its own identity rather than a user's.

        - `type: optional "agent_actor"`

          default: agent_actor

        - `agent_id: string`

          The agent's ID, such as "cagt_01HX...".

      - `AdminAPIKeyActor object`

        - `type: optional "admin_api_key_actor"`

          default: admin_api_key_actor

        - `admin_api_key_id: string`

        - `ip_address: string`

        - `user_agent: string`

      - `ServiceAccountActor object`

        - `type: optional "service_account_actor"`

          default: service_account_actor

        - `ip_address: string`

        - `service_account_id: string`

        - `user_agent: string`

      - `ScimDirectorySyncActor object`

        - `type: optional "scim_directory_sync_actor"`

          default: scim_directory_sync_actor

        - `directory_id: string`

        - `workos_event_id: string`

        - `idp_connection_type: optional string or null`

      - `FederatedIdentityActor object`

        A federated external workload authenticated via a verified OIDC token.

        Carries the verified issuer, subject, and audience claims from the
        presented JWT.

        - `type: optional "federated_identity_actor"`

          default: federated_identity_actor

        - `issuer: string`

        - `subject: string`

        - `audience: optional array of string`

        - `ip_address: optional string or null`

        - `user_agent: optional string or null`

      - `FederatedActor object`

        An external identity asserted by a trusted provider — a cloud-provider
        gateway or a customer-registered federation issuer — acting without an
        Anthropic-provisioned account or service account.

        - `type: optional "federated_actor"`

          default: federated_actor

        - `provider: Aws or Azure or Gcp or Oidc`

          - `Aws object`

            Asserting party: the AWS account the organization is bound to.

            - `type: optional "aws"`

              default: aws

            - `account_id: string`

            - `signed_principal: string`

              The AWS-signed ARN of the IAM principal that requested the token.

          - `Azure object`

            Asserting party: the Azure subscription the organization is bound to.

            - `type: optional "azure"`

              default: azure

            - `subscription_id: string`

          - `Gcp object`

            Asserting party: the GCP project the organization is bound to.

            - `type: optional "gcp"`

              default: gcp

            - `project_number: string`

          - `Oidc object`

            Asserting party: a customer-registered OIDC federation issuer.

            - `type: optional "oidc"`

              default: oidc

            - `issuer: optional string or null`

              The federation issuer's URL. Null when the presented credential failed verification.

        - `ip_address: optional string or null`

        - `subject: optional string or null`

          The provider's verified identifier for the caller; its form depends on the provider.

        - `user_agent: optional string or null`

      - `AttestedDeviceActor object`

        An attested mobile device authenticated via Apple App Attest.

        - `type: optional "attested_device_actor"`

          default: attested_device_actor

        - `external_client_id: string`

        - `kid_hash: string`

        - `ip_address: optional string or null`

        - `user_agent: optional string or null`

    - `id: optional string`

      Unique identifier for the activity e.g. 'activity_abcd1234'

    - `created_at: optional string`

      When this activity occurred.

      format: date-time

    - `organization_id: optional string or null`

      Organization ID this activity is associated with

    - `organization_uuid: optional string or null`

      Organization UUID where the activity occurred. Null when the activity is not tied to an organization (for example, login and logout events or calls to the Compliance API).

  - `OrgWarningAppealSubmitted object`

    A member sent Anthropic a request to review a usage policy warning.

    - `type: optional "org_warning_appeal_submitted"`

      default: org_warning_appeal_submitted

    - `actor: APIActor or UserActor or UnauthenticatedUserActor or 9 more`

      - `APIActor object`

        - `type: optional "api_actor"`

          default: api_actor

        - `api_key_id: string`

        - `ip_address: string`

        - `user_agent: string`

      - `UserActor object`

        - `type: optional "user_actor"`

          default: user_actor

        - `email_address: string`

          format: email

        - `ip_address: string`

        - `user_agent: string`

        - `user_id: string`

      - `UnauthenticatedUserActor object`

        - `type: optional "unauthenticated_user_actor"`

          default: unauthenticated_user_actor

        - `ip_address: string`

        - `user_agent: string`

        - `unauthenticated_email_address: optional string or null`

          format: email

      - `AnthropicActor object`

        - `type: optional "anthropic_actor"`

          default: anthropic_actor

        - `email_address: optional string or null`

          format: email

      - `SystemActor object`

        Automated background processing performed by Anthropic systems, acting
        without a user or customer credential.

        - `type: optional "system_actor"`

          default: system_actor

        - `service: optional string or null`

          Name of the automated process that performed the action, when known.

      - `AgentActor object`

        An agent acting under its own identity rather than a user's.

        - `type: optional "agent_actor"`

          default: agent_actor

        - `agent_id: string`

          The agent's ID, such as "cagt_01HX...".

      - `AdminAPIKeyActor object`

        - `type: optional "admin_api_key_actor"`

          default: admin_api_key_actor

        - `admin_api_key_id: string`

        - `ip_address: string`

        - `user_agent: string`

      - `ServiceAccountActor object`

        - `type: optional "service_account_actor"`

          default: service_account_actor

        - `ip_address: string`

        - `service_account_id: string`

        - `user_agent: string`

      - `ScimDirectorySyncActor object`

        - `type: optional "scim_directory_sync_actor"`

          default: scim_directory_sync_actor

        - `directory_id: string`

        - `workos_event_id: string`

        - `idp_connection_type: optional string or null`

      - `FederatedIdentityActor object`

        A federated external workload authenticated via a verified OIDC token.

        Carries the verified issuer, subject, and audience claims from the
        presented JWT.

        - `type: optional "federated_identity_actor"`

          default: federated_identity_actor

        - `issuer: string`

        - `subject: string`

        - `audience: optional array of string`

        - `ip_address: optional string or null`

        - `user_agent: optional string or null`

      - `FederatedActor object`

        An external identity asserted by a trusted provider — a cloud-provider
        gateway or a customer-registered federation issuer — acting without an
        Anthropic-provisioned account or service account.

        - `type: optional "federated_actor"`

          default: federated_actor

        - `provider: Aws or Azure or Gcp or Oidc`

          - `Aws object`

            Asserting party: the AWS account the organization is bound to.

            - `type: optional "aws"`

              default: aws

            - `account_id: string`

            - `signed_principal: string`

              The AWS-signed ARN of the IAM principal that requested the token.

          - `Azure object`

            Asserting party: the Azure subscription the organization is bound to.

            - `type: optional "azure"`

              default: azure

            - `subscription_id: string`

          - `Gcp object`

            Asserting party: the GCP project the organization is bound to.

            - `type: optional "gcp"`

              default: gcp

            - `project_number: string`

          - `Oidc object`

            Asserting party: a customer-registered OIDC federation issuer.

            - `type: optional "oidc"`

              default: oidc

            - `issuer: optional string or null`

              The federation issuer's URL. Null when the presented credential failed verification.

        - `ip_address: optional string or null`

        - `subject: optional string or null`

          The provider's verified identifier for the caller; its form depends on the provider.

        - `user_agent: optional string or null`

      - `AttestedDeviceActor object`

        An attested mobile device authenticated via Apple App Attest.

        - `type: optional "attested_device_actor"`

          default: attested_device_actor

        - `external_client_id: string`

        - `kid_hash: string`

        - `ip_address: optional string or null`

        - `user_agent: optional string or null`

    - `warning_appeal_id: string`

      Tagged ID of the request, e.g. "wapl_01HX...".

    - `id: optional string`

      Unique identifier for the activity e.g. 'activity_abcd1234'

    - `created_at: optional string`

      When this activity occurred.

      format: date-time

    - `organization_id: optional string or null`

      Organization ID this activity is associated with

    - `organization_uuid: optional string or null`

      Organization UUID where the activity occurred. Null when the activity is not tied to an organization (for example, login and logout events or calls to the Compliance API).

  - `OrgWorkAcrossAppsDisabled object`

    The organization's "Let Claude work across apps" setting was turned off.

    - `type: optional "org_work_across_apps_disabled"`

      default: org_work_across_apps_disabled

    - `actor: APIActor or UserActor or UnauthenticatedUserActor or 9 more`

      - `APIActor object`

        - `type: optional "api_actor"`

          default: api_actor

        - `api_key_id: string`

        - `ip_address: string`

        - `user_agent: string`

      - `UserActor object`

        - `type: optional "user_actor"`

          default: user_actor

        - `email_address: string`

          format: email

        - `ip_address: string`

        - `user_agent: string`

        - `user_id: string`

      - `UnauthenticatedUserActor object`

        - `type: optional "unauthenticated_user_actor"`

          default: unauthenticated_user_actor

        - `ip_address: string`

        - `user_agent: string`

        - `unauthenticated_email_address: optional string or null`

          format: email

      - `AnthropicActor object`

        - `type: optional "anthropic_actor"`

          default: anthropic_actor

        - `email_address: optional string or null`

          format: email

      - `SystemActor object`

        Automated background processing performed by Anthropic systems, acting
        without a user or customer credential.

        - `type: optional "system_actor"`

          default: system_actor

        - `service: optional string or null`

          Name of the automated process that performed the action, when known.

      - `AgentActor object`

        An agent acting under its own identity rather than a user's.

        - `type: optional "agent_actor"`

          default: agent_actor

        - `agent_id: string`

          The agent's ID, such as "cagt_01HX...".

      - `AdminAPIKeyActor object`

        - `type: optional "admin_api_key_actor"`

          default: admin_api_key_actor

        - `admin_api_key_id: string`

        - `ip_address: string`

        - `user_agent: string`

      - `ServiceAccountActor object`

        - `type: optional "service_account_actor"`

          default: service_account_actor

        - `ip_address: string`

        - `service_account_id: string`

        - `user_agent: string`

      - `ScimDirectorySyncActor object`

        - `type: optional "scim_directory_sync_actor"`

          default: scim_directory_sync_actor

        - `directory_id: string`

        - `workos_event_id: string`

        - `idp_connection_type: optional string or null`

      - `FederatedIdentityActor object`

        A federated external workload authenticated via a verified OIDC token.

        Carries the verified issuer, subject, and audience claims from the
        presented JWT.

        - `type: optional "federated_identity_actor"`

          default: federated_identity_actor

        - `issuer: string`

        - `subject: string`

        - `audience: optional array of string`

        - `ip_address: optional string or null`

        - `user_agent: optional string or null`

      - `FederatedActor object`

        An external identity asserted by a trusted provider — a cloud-provider
        gateway or a customer-registered federation issuer — acting without an
        Anthropic-provisioned account or service account.

        - `type: optional "federated_actor"`

          default: federated_actor

        - `provider: Aws or Azure or Gcp or Oidc`

          - `Aws object`

            Asserting party: the AWS account the organization is bound to.

            - `type: optional "aws"`

              default: aws

            - `account_id: string`

            - `signed_principal: string`

              The AWS-signed ARN of the IAM principal that requested the token.

          - `Azure object`

            Asserting party: the Azure subscription the organization is bound to.

            - `type: optional "azure"`

              default: azure

            - `subscription_id: string`

          - `Gcp object`

            Asserting party: the GCP project the organization is bound to.

            - `type: optional "gcp"`

              default: gcp

            - `project_number: string`

          - `Oidc object`

            Asserting party: a customer-registered OIDC federation issuer.

            - `type: optional "oidc"`

              default: oidc

            - `issuer: optional string or null`

              The federation issuer's URL. Null when the presented credential failed verification.

        - `ip_address: optional string or null`

        - `subject: optional string or null`

          The provider's verified identifier for the caller; its form depends on the provider.

        - `user_agent: optional string or null`

      - `AttestedDeviceActor object`

        An attested mobile device authenticated via Apple App Attest.

        - `type: optional "attested_device_actor"`

          default: attested_device_actor

        - `external_client_id: string`

        - `kid_hash: string`

        - `ip_address: optional string or null`

        - `user_agent: optional string or null`

    - `id: optional string`

      Unique identifier for the activity e.g. 'activity_abcd1234'

    - `created_at: optional string`

      When this activity occurred.

      format: date-time

    - `current_value: optional boolean or null`

      Setting value immediately after this change

    - `organization_id: optional string or null`

      Organization ID this activity is associated with

    - `organization_uuid: optional string or null`

      Organization UUID where the activity occurred. Null when the activity is not tied to an organization (for example, login and logout events or calls to the Compliance API).

    - `previous_value: optional boolean or null`

      Setting value immediately before this change

  - `OrgWorkAcrossAppsEnabled object`

    The organization's "Let Claude work across apps" setting was turned on.

    - `type: optional "org_work_across_apps_enabled"`

      default: org_work_across_apps_enabled

    - `actor: APIActor or UserActor or UnauthenticatedUserActor or 9 more`

      - `APIActor object`

        - `type: optional "api_actor"`

          default: api_actor

        - `api_key_id: string`

        - `ip_address: string`

        - `user_agent: string`

      - `UserActor object`

        - `type: optional "user_actor"`

          default: user_actor

        - `email_address: string`

          format: email

        - `ip_address: string`

        - `user_agent: string`

        - `user_id: string`

      - `UnauthenticatedUserActor object`

        - `type: optional "unauthenticated_user_actor"`

          default: unauthenticated_user_actor

        - `ip_address: string`

        - `user_agent: string`

        - `unauthenticated_email_address: optional string or null`

          format: email

      - `AnthropicActor object`

        - `type: optional "anthropic_actor"`

          default: anthropic_actor

        - `email_address: optional string or null`

          format: email

      - `SystemActor object`

        Automated background processing performed by Anthropic systems, acting
        without a user or customer credential.

        - `type: optional "system_actor"`

          default: system_actor

        - `service: optional string or null`

          Name of the automated process that performed the action, when known.

      - `AgentActor object`

        An agent acting under its own identity rather than a user's.

        - `type: optional "agent_actor"`

          default: agent_actor

        - `agent_id: string`

          The agent's ID, such as "cagt_01HX...".

      - `AdminAPIKeyActor object`

        - `type: optional "admin_api_key_actor"`

          default: admin_api_key_actor

        - `admin_api_key_id: string`

        - `ip_address: string`

        - `user_agent: string`

      - `ServiceAccountActor object`

        - `type: optional "service_account_actor"`

          default: service_account_actor

        - `ip_address: string`

        - `service_account_id: string`

        - `user_agent: string`

      - `ScimDirectorySyncActor object`

        - `type: optional "scim_directory_sync_actor"`

          default: scim_directory_sync_actor

        - `directory_id: string`

        - `workos_event_id: string`

        - `idp_connection_type: optional string or null`

      - `FederatedIdentityActor object`

        A federated external workload authenticated via a verified OIDC token.

        Carries the verified issuer, subject, and audience claims from the
        presented JWT.

        - `type: optional "federated_identity_actor"`

          default: federated_identity_actor

        - `issuer: string`

        - `subject: string`

        - `audience: optional array of string`

        - `ip_address: optional string or null`

        - `user_agent: optional string or null`

      - `FederatedActor object`

        An external identity asserted by a trusted provider — a cloud-provider
        gateway or a customer-registered federation issuer — acting without an
        Anthropic-provisioned account or service account.

        - `type: optional "federated_actor"`

          default: federated_actor

        - `provider: Aws or Azure or Gcp or Oidc`

          - `Aws object`

            Asserting party: the AWS account the organization is bound to.

            - `type: optional "aws"`

              default: aws

            - `account_id: string`

            - `signed_principal: string`

              The AWS-signed ARN of the IAM principal that requested the token.

          - `Azure object`

            Asserting party: the Azure subscription the organization is bound to.

            - `type: optional "azure"`

              default: azure

            - `subscription_id: string`

          - `Gcp object`

            Asserting party: the GCP project the organization is bound to.

            - `type: optional "gcp"`

              default: gcp

            - `project_number: string`

          - `Oidc object`

            Asserting party: a customer-registered OIDC federation issuer.

            - `type: optional "oidc"`

              default: oidc

            - `issuer: optional string or null`

              The federation issuer's URL. Null when the presented credential failed verification.

        - `ip_address: optional string or null`

        - `subject: optional string or null`

          The provider's verified identifier for the caller; its form depends on the provider.

        - `user_agent: optional string or null`

      - `AttestedDeviceActor object`

        An attested mobile device authenticated via Apple App Attest.

        - `type: optional "attested_device_actor"`

          default: attested_device_actor

        - `external_client_id: string`

        - `kid_hash: string`

        - `ip_address: optional string or null`

        - `user_agent: optional string or null`

    - `id: optional string`

      Unique identifier for the activity e.g. 'activity_abcd1234'

    - `created_at: optional string`

      When this activity occurred.

      format: date-time

    - `current_value: optional boolean or null`

      Setting value immediately after this change

    - `organization_id: optional string or null`

      Organization ID this activity is associated with

    - `organization_uuid: optional string or null`

      Organization UUID where the activity occurred. Null when the activity is not tied to an organization (for example, login and logout events or calls to the Compliance API).

    - `previous_value: optional boolean or null`

      Setting value immediately before this change

  - `OrgWorkspacePolicyUpdated object`

    An organization updated its Workspace Policy. Each member is included only when the organization is enabled for it.

    - `type: optional "org_workspace_policy_updated"`

      default: org_workspace_policy_updated

    - `actor: APIActor or UserActor or UnauthenticatedUserActor or 9 more`

      - `APIActor object`

        - `type: optional "api_actor"`

          default: api_actor

        - `api_key_id: string`

        - `ip_address: string`

        - `user_agent: string`

      - `UserActor object`

        - `type: optional "user_actor"`

          default: user_actor

        - `email_address: string`

          format: email

        - `ip_address: string`

        - `user_agent: string`

        - `user_id: string`

      - `UnauthenticatedUserActor object`

        - `type: optional "unauthenticated_user_actor"`

          default: unauthenticated_user_actor

        - `ip_address: string`

        - `user_agent: string`

        - `unauthenticated_email_address: optional string or null`

          format: email

      - `AnthropicActor object`

        - `type: optional "anthropic_actor"`

          default: anthropic_actor

        - `email_address: optional string or null`

          format: email

      - `SystemActor object`

        Automated background processing performed by Anthropic systems, acting
        without a user or customer credential.

        - `type: optional "system_actor"`

          default: system_actor

        - `service: optional string or null`

          Name of the automated process that performed the action, when known.

      - `AgentActor object`

        An agent acting under its own identity rather than a user's.

        - `type: optional "agent_actor"`

          default: agent_actor

        - `agent_id: string`

          The agent's ID, such as "cagt_01HX...".

      - `AdminAPIKeyActor object`

        - `type: optional "admin_api_key_actor"`

          default: admin_api_key_actor

        - `admin_api_key_id: string`

        - `ip_address: string`

        - `user_agent: string`

      - `ServiceAccountActor object`

        - `type: optional "service_account_actor"`

          default: service_account_actor

        - `ip_address: string`

        - `service_account_id: string`

        - `user_agent: string`

      - `ScimDirectorySyncActor object`

        - `type: optional "scim_directory_sync_actor"`

          default: scim_directory_sync_actor

        - `directory_id: string`

        - `workos_event_id: string`

        - `idp_connection_type: optional string or null`

      - `FederatedIdentityActor object`

        A federated external workload authenticated via a verified OIDC token.

        Carries the verified issuer, subject, and audience claims from the
        presented JWT.

        - `type: optional "federated_identity_actor"`

          default: federated_identity_actor

        - `issuer: string`

        - `subject: string`

        - `audience: optional array of string`

        - `ip_address: optional string or null`

        - `user_agent: optional string or null`

      - `FederatedActor object`

        An external identity asserted by a trusted provider — a cloud-provider
        gateway or a customer-registered federation issuer — acting without an
        Anthropic-provisioned account or service account.

        - `type: optional "federated_actor"`

          default: federated_actor

        - `provider: Aws or Azure or Gcp or Oidc`

          - `Aws object`

            Asserting party: the AWS account the organization is bound to.

            - `type: optional "aws"`

              default: aws

            - `account_id: string`

            - `signed_principal: string`

              The AWS-signed ARN of the IAM principal that requested the token.

          - `Azure object`

            Asserting party: the Azure subscription the organization is bound to.

            - `type: optional "azure"`

              default: azure

            - `subscription_id: string`

          - `Gcp object`

            Asserting party: the GCP project the organization is bound to.

            - `type: optional "gcp"`

              default: gcp

            - `project_number: string`

          - `Oidc object`

            Asserting party: a customer-registered OIDC federation issuer.

            - `type: optional "oidc"`

              default: oidc

            - `issuer: optional string or null`

              The federation issuer's URL. Null when the presented credential failed verification.

        - `ip_address: optional string or null`

        - `subject: optional string or null`

          The provider's verified identifier for the caller; its form depends on the provider.

        - `user_agent: optional string or null`

      - `AttestedDeviceActor object`

        An attested mobile device authenticated via Apple App Attest.

        - `type: optional "attested_device_actor"`

          default: attested_device_actor

        - `external_client_id: string`

        - `kid_hash: string`

        - `ip_address: optional string or null`

        - `user_agent: optional string or null`

    - `id: optional string`

      Unique identifier for the activity e.g. 'activity_abcd1234'

    - `created_at: optional string`

      When this activity occurred.

      format: date-time

    - `external_key: optional Optional or RequiredAny or RequiredSpecific or null`

      Whether a Workspace that retains inference data must have a customer-managed key, and which keys it may use, after the update

      - `Optional object`

        A Workspace does not have to have a customer-managed key.

        - `type: optional "optional"`

          default: optional

      - `RequiredAny object`

        A Workspace that retains inference data must have a customer-managed key; any key is allowed.

        - `type: optional "required_any"`

          default: required_any

      - `RequiredSpecific object`

        A Workspace that retains inference data must use a listed customer-managed key, or one bound to its user profile.

        - `type: optional "required_specific"`

          default: required_specific

        - `external_key_ids: optional array of string`

          Tagged IDs of the keys not bound to a user profile that a Workspace may use, in order

    - `human_review: optional Optional or RequiredEnabled or RequiredDisabled or null`

      Whether a Workspace that retains inference data must have human review on or off, after the update

      - `Optional object`

        A Workspace may have human review on or off.

        - `type: optional "optional"`

          default: optional

        - `default: "disabled" or "enabled" or "unspecified"`

          The policy's default human review setting, which neither restricts nor changes any Workspace

          - `"disabled"`

          - `"enabled"`

          - `"unspecified"`

      - `RequiredEnabled object`

        A Workspace that retains inference data must have human review on.

        - `type: optional "required_enabled"`

          default: required_enabled

      - `RequiredDisabled object`

        A Workspace that retains inference data must have human review off.

        - `type: optional "required_disabled"`

          default: required_disabled

    - `organization_id: optional string or null`

      Organization ID this activity is associated with

    - `organization_uuid: optional string or null`

      Organization UUID where the activity occurred. Null when the activity is not tied to an organization (for example, login and logout events or calls to the Compliance API).

    - `safeguards_storage: optional Optional or RequiredAny or RequiredSpecific or null`

      Whether a Workspace that retains inference data must keep its safeguards data in External Storage, and which storage it may use, after the update

      - `Optional object`

        A Workspace does not have to use External Storage for this purpose.

        - `type: optional "optional"`

          default: optional

      - `RequiredAny object`

        A Workspace that retains inference data must use External Storage for this purpose; any storage is allowed.

        - `type: optional "required_any"`

          default: required_any

      - `RequiredSpecific object`

        A Workspace that retains inference data must use listed External Storage for this purpose, or storage bound to its user profile.

        - `type: optional "required_specific"`

          default: required_specific

        - `external_storage_ids: optional array of string`

          Tagged IDs of the External Storage not bound to a user profile that a Workspace may use for this purpose, in order

    - `transcripts_storage: optional Optional or RequiredAny or RequiredSpecific or null`

      Whether a Workspace that retains inference data must keep copies of its transcripts and cases in External Storage, and which storage it may use, after the update

      - `Optional object`

        A Workspace does not have to use External Storage for this purpose.

        - `type: optional "optional"`

          default: optional

      - `RequiredAny object`

        A Workspace that retains inference data must use External Storage for this purpose; any storage is allowed.

        - `type: optional "required_any"`

          default: required_any

      - `RequiredSpecific object`

        A Workspace that retains inference data must use listed External Storage for this purpose, or storage bound to its user profile.

        - `type: optional "required_specific"`

          default: required_specific

        - `external_storage_ids: optional array of string`

          Tagged IDs of the External Storage not bound to a user profile that a Workspace may use for this purpose, in order

  - `OrganizationAddressUpdated object`

    The organization's billing or shipping address was updated.

    - `type: optional "organization_address_updated"`

      default: organization_address_updated

    - `actor: APIActor or UserActor or UnauthenticatedUserActor or 9 more`

      - `APIActor object`

        - `type: optional "api_actor"`

          default: api_actor

        - `api_key_id: string`

        - `ip_address: string`

        - `user_agent: string`

      - `UserActor object`

        - `type: optional "user_actor"`

          default: user_actor

        - `email_address: string`

          format: email

        - `ip_address: string`

        - `user_agent: string`

        - `user_id: string`

      - `UnauthenticatedUserActor object`

        - `type: optional "unauthenticated_user_actor"`

          default: unauthenticated_user_actor

        - `ip_address: string`

        - `user_agent: string`

        - `unauthenticated_email_address: optional string or null`

          format: email

      - `AnthropicActor object`

        - `type: optional "anthropic_actor"`

          default: anthropic_actor

        - `email_address: optional string or null`

          format: email

      - `SystemActor object`

        Automated background processing performed by Anthropic systems, acting
        without a user or customer credential.

        - `type: optional "system_actor"`

          default: system_actor

        - `service: optional string or null`

          Name of the automated process that performed the action, when known.

      - `AgentActor object`

        An agent acting under its own identity rather than a user's.

        - `type: optional "agent_actor"`

          default: agent_actor

        - `agent_id: string`

          The agent's ID, such as "cagt_01HX...".

      - `AdminAPIKeyActor object`

        - `type: optional "admin_api_key_actor"`

          default: admin_api_key_actor

        - `admin_api_key_id: string`

        - `ip_address: string`

        - `user_agent: string`

      - `ServiceAccountActor object`

        - `type: optional "service_account_actor"`

          default: service_account_actor

        - `ip_address: string`

        - `service_account_id: string`

        - `user_agent: string`

      - `ScimDirectorySyncActor object`

        - `type: optional "scim_directory_sync_actor"`

          default: scim_directory_sync_actor

        - `directory_id: string`

        - `workos_event_id: string`

        - `idp_connection_type: optional string or null`

      - `FederatedIdentityActor object`

        A federated external workload authenticated via a verified OIDC token.

        Carries the verified issuer, subject, and audience claims from the
        presented JWT.

        - `type: optional "federated_identity_actor"`

          default: federated_identity_actor

        - `issuer: string`

        - `subject: string`

        - `audience: optional array of string`

        - `ip_address: optional string or null`

        - `user_agent: optional string or null`

      - `FederatedActor object`

        An external identity asserted by a trusted provider — a cloud-provider
        gateway or a customer-registered federation issuer — acting without an
        Anthropic-provisioned account or service account.

        - `type: optional "federated_actor"`

          default: federated_actor

        - `provider: Aws or Azure or Gcp or Oidc`

          - `Aws object`

            Asserting party: the AWS account the organization is bound to.

            - `type: optional "aws"`

              default: aws

            - `account_id: string`

            - `signed_principal: string`

              The AWS-signed ARN of the IAM principal that requested the token.

          - `Azure object`

            Asserting party: the Azure subscription the organization is bound to.

            - `type: optional "azure"`

              default: azure

            - `subscription_id: string`

          - `Gcp object`

            Asserting party: the GCP project the organization is bound to.

            - `type: optional "gcp"`

              default: gcp

            - `project_number: string`

          - `Oidc object`

            Asserting party: a customer-registered OIDC federation issuer.

            - `type: optional "oidc"`

              default: oidc

            - `issuer: optional string or null`

              The federation issuer's URL. Null when the presented credential failed verification.

        - `ip_address: optional string or null`

        - `subject: optional string or null`

          The provider's verified identifier for the caller; its form depends on the provider.

        - `user_agent: optional string or null`

      - `AttestedDeviceActor object`

        An attested mobile device authenticated via Apple App Attest.

        - `type: optional "attested_device_actor"`

          default: attested_device_actor

        - `external_client_id: string`

        - `kid_hash: string`

        - `ip_address: optional string or null`

        - `user_agent: optional string or null`

    - `id: optional string`

      Unique identifier for the activity e.g. 'activity_abcd1234'

    - `billing_address_updated: optional boolean or null`

      Whether the billing address was updated.

    - `billing_name_updated: optional boolean or null`

      Whether the billing name was updated.

    - `created_at: optional string`

      When this activity occurred.

      format: date-time

    - `organization_id: optional string or null`

      Organization ID this activity is associated with

    - `organization_uuid: optional string or null`

      Organization UUID where the activity occurred. Null when the activity is not tied to an organization (for example, login and logout events or calls to the Compliance API).

    - `shipping_address_updated: optional boolean or null`

      Whether the shipping address was updated.

    - `shipping_name_updated: optional boolean or null`

      Whether the shipping name was updated.

  - `OrganizationIconDeleted object`

    Organization's custom icon deleted.

    - `type: optional "organization_icon_deleted"`

      default: organization_icon_deleted

    - `actor: APIActor or UserActor or UnauthenticatedUserActor or 9 more`

      - `APIActor object`

        - `type: optional "api_actor"`

          default: api_actor

        - `api_key_id: string`

        - `ip_address: string`

        - `user_agent: string`

      - `UserActor object`

        - `type: optional "user_actor"`

          default: user_actor

        - `email_address: string`

          format: email

        - `ip_address: string`

        - `user_agent: string`

        - `user_id: string`

      - `UnauthenticatedUserActor object`

        - `type: optional "unauthenticated_user_actor"`

          default: unauthenticated_user_actor

        - `ip_address: string`

        - `user_agent: string`

        - `unauthenticated_email_address: optional string or null`

          format: email

      - `AnthropicActor object`

        - `type: optional "anthropic_actor"`

          default: anthropic_actor

        - `email_address: optional string or null`

          format: email

      - `SystemActor object`

        Automated background processing performed by Anthropic systems, acting
        without a user or customer credential.

        - `type: optional "system_actor"`

          default: system_actor

        - `service: optional string or null`

          Name of the automated process that performed the action, when known.

      - `AgentActor object`

        An agent acting under its own identity rather than a user's.

        - `type: optional "agent_actor"`

          default: agent_actor

        - `agent_id: string`

          The agent's ID, such as "cagt_01HX...".

      - `AdminAPIKeyActor object`

        - `type: optional "admin_api_key_actor"`

          default: admin_api_key_actor

        - `admin_api_key_id: string`

        - `ip_address: string`

        - `user_agent: string`

      - `ServiceAccountActor object`

        - `type: optional "service_account_actor"`

          default: service_account_actor

        - `ip_address: string`

        - `service_account_id: string`

        - `user_agent: string`

      - `ScimDirectorySyncActor object`

        - `type: optional "scim_directory_sync_actor"`

          default: scim_directory_sync_actor

        - `directory_id: string`

        - `workos_event_id: string`

        - `idp_connection_type: optional string or null`

      - `FederatedIdentityActor object`

        A federated external workload authenticated via a verified OIDC token.

        Carries the verified issuer, subject, and audience claims from the
        presented JWT.

        - `type: optional "federated_identity_actor"`

          default: federated_identity_actor

        - `issuer: string`

        - `subject: string`

        - `audience: optional array of string`

        - `ip_address: optional string or null`

        - `user_agent: optional string or null`

      - `FederatedActor object`

        An external identity asserted by a trusted provider — a cloud-provider
        gateway or a customer-registered federation issuer — acting without an
        Anthropic-provisioned account or service account.

        - `type: optional "federated_actor"`

          default: federated_actor

        - `provider: Aws or Azure or Gcp or Oidc`

          - `Aws object`

            Asserting party: the AWS account the organization is bound to.

            - `type: optional "aws"`

              default: aws

            - `account_id: string`

            - `signed_principal: string`

              The AWS-signed ARN of the IAM principal that requested the token.

          - `Azure object`

            Asserting party: the Azure subscription the organization is bound to.

            - `type: optional "azure"`

              default: azure

            - `subscription_id: string`

          - `Gcp object`

            Asserting party: the GCP project the organization is bound to.

            - `type: optional "gcp"`

              default: gcp

            - `project_number: string`

          - `Oidc object`

            Asserting party: a customer-registered OIDC federation issuer.

            - `type: optional "oidc"`

              default: oidc

            - `issuer: optional string or null`

              The federation issuer's URL. Null when the presented credential failed verification.

        - `ip_address: optional string or null`

        - `subject: optional string or null`

          The provider's verified identifier for the caller; its form depends on the provider.

        - `user_agent: optional string or null`

      - `AttestedDeviceActor object`

        An attested mobile device authenticated via Apple App Attest.

        - `type: optional "attested_device_actor"`

          default: attested_device_actor

        - `external_client_id: string`

        - `kid_hash: string`

        - `ip_address: optional string or null`

        - `user_agent: optional string or null`

    - `id: optional string`

      Unique identifier for the activity e.g. 'activity_abcd1234'

    - `created_at: optional string`

      When this activity occurred.

      format: date-time

    - `organization_id: optional string or null`

      Organization ID this activity is associated with

    - `organization_uuid: optional string or null`

      Organization UUID where the activity occurred. Null when the activity is not tied to an organization (for example, login and logout events or calls to the Compliance API).

  - `OrganizationIconUpdated object`

    Organization's custom icon uploaded or replaced.

    - `type: optional "organization_icon_updated"`

      default: organization_icon_updated

    - `actor: APIActor or UserActor or UnauthenticatedUserActor or 9 more`

      - `APIActor object`

        - `type: optional "api_actor"`

          default: api_actor

        - `api_key_id: string`

        - `ip_address: string`

        - `user_agent: string`

      - `UserActor object`

        - `type: optional "user_actor"`

          default: user_actor

        - `email_address: string`

          format: email

        - `ip_address: string`

        - `user_agent: string`

        - `user_id: string`

      - `UnauthenticatedUserActor object`

        - `type: optional "unauthenticated_user_actor"`

          default: unauthenticated_user_actor

        - `ip_address: string`

        - `user_agent: string`

        - `unauthenticated_email_address: optional string or null`

          format: email

      - `AnthropicActor object`

        - `type: optional "anthropic_actor"`

          default: anthropic_actor

        - `email_address: optional string or null`

          format: email

      - `SystemActor object`

        Automated background processing performed by Anthropic systems, acting
        without a user or customer credential.

        - `type: optional "system_actor"`

          default: system_actor

        - `service: optional string or null`

          Name of the automated process that performed the action, when known.

      - `AgentActor object`

        An agent acting under its own identity rather than a user's.

        - `type: optional "agent_actor"`

          default: agent_actor

        - `agent_id: string`

          The agent's ID, such as "cagt_01HX...".

      - `AdminAPIKeyActor object`

        - `type: optional "admin_api_key_actor"`

          default: admin_api_key_actor

        - `admin_api_key_id: string`

        - `ip_address: string`

        - `user_agent: string`

      - `ServiceAccountActor object`

        - `type: optional "service_account_actor"`

          default: service_account_actor

        - `ip_address: string`

        - `service_account_id: string`

        - `user_agent: string`

      - `ScimDirectorySyncActor object`

        - `type: optional "scim_directory_sync_actor"`

          default: scim_directory_sync_actor

        - `directory_id: string`

        - `workos_event_id: string`

        - `idp_connection_type: optional string or null`

      - `FederatedIdentityActor object`

        A federated external workload authenticated via a verified OIDC token.

        Carries the verified issuer, subject, and audience claims from the
        presented JWT.

        - `type: optional "federated_identity_actor"`

          default: federated_identity_actor

        - `issuer: string`

        - `subject: string`

        - `audience: optional array of string`

        - `ip_address: optional string or null`

        - `user_agent: optional string or null`

      - `FederatedActor object`

        An external identity asserted by a trusted provider — a cloud-provider
        gateway or a customer-registered federation issuer — acting without an
        Anthropic-provisioned account or service account.

        - `type: optional "federated_actor"`

          default: federated_actor

        - `provider: Aws or Azure or Gcp or Oidc`

          - `Aws object`

            Asserting party: the AWS account the organization is bound to.

            - `type: optional "aws"`

              default: aws

            - `account_id: string`

            - `signed_principal: string`

              The AWS-signed ARN of the IAM principal that requested the token.

          - `Azure object`

            Asserting party: the Azure subscription the organization is bound to.

            - `type: optional "azure"`

              default: azure

            - `subscription_id: string`

          - `Gcp object`

            Asserting party: the GCP project the organization is bound to.

            - `type: optional "gcp"`

              default: gcp

            - `project_number: string`

          - `Oidc object`

            Asserting party: a customer-registered OIDC federation issuer.

            - `type: optional "oidc"`

              default: oidc

            - `issuer: optional string or null`

              The federation issuer's URL. Null when the presented credential failed verification.

        - `ip_address: optional string or null`

        - `subject: optional string or null`

          The provider's verified identifier for the caller; its form depends on the provider.

        - `user_agent: optional string or null`

      - `AttestedDeviceActor object`

        An attested mobile device authenticated via Apple App Attest.

        - `type: optional "attested_device_actor"`

          default: attested_device_actor

        - `external_client_id: string`

        - `kid_hash: string`

        - `ip_address: optional string or null`

        - `user_agent: optional string or null`

    - `id: optional string`

      Unique identifier for the activity e.g. 'activity_abcd1234'

    - `created_at: optional string`

      When this activity occurred.

      format: date-time

    - `organization_id: optional string or null`

      Organization ID this activity is associated with

    - `organization_uuid: optional string or null`

      Organization UUID where the activity occurred. Null when the activity is not tied to an organization (for example, login and logout events or calls to the Compliance API).

  - `ClaudeOrganizationSettingsUpdated object`

    Organization settings were updated.

    - `type: optional "claude_organization_settings_updated"`

      default: claude_organization_settings_updated

    - `actor: APIActor or UserActor or UnauthenticatedUserActor or 9 more`

      - `APIActor object`

        - `type: optional "api_actor"`

          default: api_actor

        - `api_key_id: string`

        - `ip_address: string`

        - `user_agent: string`

      - `UserActor object`

        - `type: optional "user_actor"`

          default: user_actor

        - `email_address: string`

          format: email

        - `ip_address: string`

        - `user_agent: string`

        - `user_id: string`

      - `UnauthenticatedUserActor object`

        - `type: optional "unauthenticated_user_actor"`

          default: unauthenticated_user_actor

        - `ip_address: string`

        - `user_agent: string`

        - `unauthenticated_email_address: optional string or null`

          format: email

      - `AnthropicActor object`

        - `type: optional "anthropic_actor"`

          default: anthropic_actor

        - `email_address: optional string or null`

          format: email

      - `SystemActor object`

        Automated background processing performed by Anthropic systems, acting
        without a user or customer credential.

        - `type: optional "system_actor"`

          default: system_actor

        - `service: optional string or null`

          Name of the automated process that performed the action, when known.

      - `AgentActor object`

        An agent acting under its own identity rather than a user's.

        - `type: optional "agent_actor"`

          default: agent_actor

        - `agent_id: string`

          The agent's ID, such as "cagt_01HX...".

      - `AdminAPIKeyActor object`

        - `type: optional "admin_api_key_actor"`

          default: admin_api_key_actor

        - `admin_api_key_id: string`

        - `ip_address: string`

        - `user_agent: string`

      - `ServiceAccountActor object`

        - `type: optional "service_account_actor"`

          default: service_account_actor

        - `ip_address: string`

        - `service_account_id: string`

        - `user_agent: string`

      - `ScimDirectorySyncActor object`

        - `type: optional "scim_directory_sync_actor"`

          default: scim_directory_sync_actor

        - `directory_id: string`

        - `workos_event_id: string`

        - `idp_connection_type: optional string or null`

      - `FederatedIdentityActor object`

        A federated external workload authenticated via a verified OIDC token.

        Carries the verified issuer, subject, and audience claims from the
        presented JWT.

        - `type: optional "federated_identity_actor"`

          default: federated_identity_actor

        - `issuer: string`

        - `subject: string`

        - `audience: optional array of string`

        - `ip_address: optional string or null`

        - `user_agent: optional string or null`

      - `FederatedActor object`

        An external identity asserted by a trusted provider — a cloud-provider
        gateway or a customer-registered federation issuer — acting without an
        Anthropic-provisioned account or service account.

        - `type: optional "federated_actor"`

          default: federated_actor

        - `provider: Aws or Azure or Gcp or Oidc`

          - `Aws object`

            Asserting party: the AWS account the organization is bound to.

            - `type: optional "aws"`

              default: aws

            - `account_id: string`

            - `signed_principal: string`

              The AWS-signed ARN of the IAM principal that requested the token.

          - `Azure object`

            Asserting party: the Azure subscription the organization is bound to.

            - `type: optional "azure"`

              default: azure

            - `subscription_id: string`

          - `Gcp object`

            Asserting party: the GCP project the organization is bound to.

            - `type: optional "gcp"`

              default: gcp

            - `project_number: string`

          - `Oidc object`

            Asserting party: a customer-registered OIDC federation issuer.

            - `type: optional "oidc"`

              default: oidc

            - `issuer: optional string or null`

              The federation issuer's URL. Null when the presented credential failed verification.

        - `ip_address: optional string or null`

        - `subject: optional string or null`

          The provider's verified identifier for the caller; its form depends on the provider.

        - `user_agent: optional string or null`

      - `AttestedDeviceActor object`

        An attested mobile device authenticated via Apple App Attest.

        - `type: optional "attested_device_actor"`

          default: attested_device_actor

        - `external_client_id: string`

        - `kid_hash: string`

        - `ip_address: optional string or null`

        - `user_agent: optional string or null`

    - `updates: array of Name or Capabilities or RedactContent or 187 more`

      - `Name object`

        The organization name setting was changed.

        - `type: optional "name"`

          default: name

        - `current_value: optional string or null`

          Setting value immediately after this change

        - `previous_value: optional string or null`

          Setting value immediately before this change

      - `Capabilities object`

        The organization capabilities setting was changed.

        - `type: optional "capabilities"`

          default: capabilities

        - `current_value: optional array of string or null`

          Setting value immediately after this change

        - `previous_value: optional array of string or null`

          Setting value immediately before this change

      - `RedactContent object`

        The organization content-redaction setting was changed.

        - `type: optional "redact_content"`

          default: redact_content

        - `current_value: optional boolean or null`

          Setting value immediately after this change

        - `previous_value: optional boolean or null`

          Setting value immediately before this change

      - `PublicProjectsEnabled object`

        The public projects setting was changed for the organization.

        - `type: optional "public_projects_enabled"`

          default: public_projects_enabled

        - `current_value: optional boolean or null`

          Setting value immediately after this change

        - `previous_value: optional boolean or null`

          Setting value immediately before this change

      - `WebSearchEnabled object`

        The web search setting was changed.

        - `type: optional "web_search_enabled"`

          default: web_search_enabled

        - `current_value: optional boolean or null`

          Setting value immediately after this change

        - `previous_value: optional boolean or null`

          Setting value immediately before this change

      - `GeolocationEnabled object`

        The geolocation setting was changed.

        - `type: optional "geolocation_enabled"`

          default: geolocation_enabled

        - `current_value: optional boolean or null`

          Setting value immediately after this change

        - `previous_value: optional boolean or null`

          Setting value immediately before this change

      - `EnabledSaffron object`

        The memory setting was changed for the organization.

        - `type: optional "enabled_saffron"`

          default: enabled_saffron

        - `current_value: optional boolean or null`

          Setting value immediately after this change

        - `previous_value: optional boolean or null`

          Setting value immediately before this change

      - `DataRetentionPeriods object`

        The data retention periods setting was changed for the organization.

        - `type: optional "data_retention_periods"`

          default: data_retention_periods

        - `current_value: optional array of object or null`

          Setting value immediately after this change

          - `data_type: "all" or "artifact_private" or "artifact_shared" or 2 more`

            - `"all"`

            - `"artifact_private"`

            - `"artifact_shared"`

            - `"chat"`

            - `"project"`

          - `duration: number`

            minimum: -2147483648, maximum: 2147483647

          - `timescale: "day" or "indefinite" or "month"`

            - `"day"`

            - `"indefinite"`

            - `"month"`

        - `previous_value: optional array of object or null`

          Setting value immediately before this change

          - `data_type: "all" or "artifact_private" or "artifact_shared" or 2 more`

            - `"all"`

            - `"artifact_private"`

            - `"artifact_shared"`

            - `"chat"`

            - `"project"`

          - `duration: number`

            minimum: -2147483648, maximum: 2147483647

          - `timescale: "day" or "indefinite" or "month"`

            - `"day"`

            - `"indefinite"`

            - `"month"`

      - `MembersLimit object`

        The members limit setting was changed for the organization.

        - `type: optional "members_limit"`

          default: members_limit

        - `current_value: optional number or null`

          Setting value immediately after this change

        - `previous_value: optional number or null`

          Setting value immediately before this change

      - `ClaudeAPIInArtifactsEnabled object`

        The Claude API in Artifacts setting was changed.

        - `type: optional "claude_api_in_artifacts_enabled"`

          default: claude_api_in_artifacts_enabled

        - `current_value: optional boolean or null`

          Setting value immediately after this change

        - `previous_value: optional boolean or null`

          Setting value immediately before this change

      - `SupportContactMode object`

        The support contact routing mode setting was changed for the organization.

        - `type: optional "support_contact_mode"`

          default: support_contact_mode

        - `current_value: optional "ai_support_only" or "human_support_restricted" or "unspecified" or null`

          Setting value immediately after this change

          - `"ai_support_only"`

          - `"human_support_restricted"`

          - `"unspecified"`

        - `previous_value: optional "ai_support_only" or "human_support_restricted" or "unspecified" or null`

          Setting value immediately before this change

          - `"ai_support_only"`

          - `"human_support_restricted"`

          - `"unspecified"`

      - `SupportContactAlwaysIncludeAdminsOwners object`

        The support contact always-include-admins-owners setting was changed for the organization.

        - `type: optional "support_contact_always_include_admins_owners"`

          default: support_contact_always_include_admins_owners

        - `current_value: optional boolean or null`

          Setting value immediately after this change

        - `previous_value: optional boolean or null`

          Setting value immediately before this change

      - `SupportContactDesignatedGroups object`

        The support contact designated groups setting was changed for the organization.

        - `type: optional "support_contact_designated_groups"`

          default: support_contact_designated_groups

        - `current_value: optional array of string or null`

          Setting value immediately after this change

        - `previous_value: optional array of string or null`

          Setting value immediately before this change

      - `SubscriptionItemQuotas object`

        The organization's subscription seat quotas were changed.

        - `type: optional "subscription_item_quotas"`

          default: subscription_item_quotas

        - `current_value: optional map[number] or null`

          Seat-type to quantity mapping immediately after this change. A null quantity means the item is unlimited/unmetered.

        - `previous_value: optional map[number] or null`

          Seat-type to quantity mapping immediately before this change. A null quantity means the item was unlimited/unmetered.

      - `MembersBulkSeatTierAssignment object`

        All organization members were assigned the specified seat tier.

        - `type: optional "members_bulk_seat_tier_assignment"`

          default: members_bulk_seat_tier_assignment

        - `current_value: optional string or null`

          The seat tier every member was assigned to

        - `member_count: optional number or null`

          Number of members whose seat tier was changed

        - `previous_value: optional string or null`

          Not populated; members may have held differing seat tiers before the bulk assignment

      - `ClaudeCodeWebEnabled object`

        The Claude Code cloud sessions setting was changed for the organization.

        - `type: optional "claude_code_web_enabled"`

          default: claude_code_web_enabled

        - `current_value: optional boolean or null`

          Setting value immediately after this change

        - `previous_value: optional boolean or null`

          Setting value immediately before this change

      - `ClaudeCodeDesktopBypassPermissionsEnabled object`

        The Claude Code Desktop bypass-permissions mode setting was changed for the organization.

        - `type: optional "claude_code_desktop_bypass_permissions_enabled"`

          default: claude_code_desktop_bypass_permissions_enabled

        - `current_value: optional boolean or null`

          Setting value immediately after this change

        - `previous_value: optional boolean or null`

          Setting value immediately before this change

      - `ClaudeCodeDesktopAutoPermissionsEnabled object`

        The Claude Code Desktop auto-permissions mode setting was changed for the organization.

        - `type: optional "claude_code_desktop_auto_permissions_enabled"`

          default: claude_code_desktop_auto_permissions_enabled

        - `current_value: optional boolean or null`

          Setting value immediately after this change

        - `previous_value: optional boolean or null`

          Setting value immediately before this change

      - `SkillsEnabled object`

        The Claude.ai skills setting was changed for the organization.

        - `type: optional "skills_enabled"`

          default: skills_enabled

        - `current_value: optional boolean or null`

          Setting value immediately after this change

        - `previous_value: optional boolean or null`

          Setting value immediately before this change

      - `WorkbenchCompletionFeedbackEnabled object`

        The Workbench completion feedback setting was changed for the organization.

        - `type: optional "workbench_completion_feedback_enabled"`

          default: workbench_completion_feedback_enabled

        - `current_value: optional boolean or null`

          Setting value immediately after this change

        - `previous_value: optional boolean or null`

          Setting value immediately before this change

      - `ClaudeAICompletionFeedbackEnabled object`

        The Claude.ai completion feedback setting was changed for the organization.

        - `type: optional "claude_ai_completion_feedback_enabled"`

          default: claude_ai_completion_feedback_enabled

        - `current_value: optional boolean or null`

          Setting value immediately after this change

        - `previous_value: optional boolean or null`

          Setting value immediately before this change

      - `ClaudeAIIntegrationSharingEnabled object`

        The Claude.ai integration sharing setting was changed for the organization.

        - `type: optional "claude_ai_integration_sharing_enabled"`

          default: claude_ai_integration_sharing_enabled

        - `current_value: optional boolean or null`

          Setting value immediately after this change

        - `previous_value: optional boolean or null`

          Setting value immediately before this change

      - `ClaudeAIChatSharingEnabled object`

        The Claude.ai chat sharing setting was changed for the organization.

        - `type: optional "claude_ai_chat_sharing_enabled"`

          default: claude_ai_chat_sharing_enabled

        - `current_value: optional boolean or null`

          Setting value immediately after this change

        - `previous_value: optional boolean or null`

          Setting value immediately before this change

      - `ClaudeAIChatExternalSharingEnabled object`

        The Claude.ai external chat sharing setting (inviting addresses outside the organization) was changed for the organization.

        - `type: optional "claude_ai_chat_external_sharing_enabled"`

          default: claude_ai_chat_external_sharing_enabled

        - `current_value: optional boolean or null`

          Setting value immediately after this change

        - `previous_value: optional boolean or null`

          Setting value immediately before this change

      - `ClaudeAICcrSharingEnabled object`

        The Claude.ai remote Claude Code session sharing setting was changed for the organization.

        - `type: optional "claude_ai_ccr_sharing_enabled"`

          default: claude_ai_ccr_sharing_enabled

        - `current_value: optional boolean or null`

          Setting value immediately after this change

        - `previous_value: optional boolean or null`

          Setting value immediately before this change

      - `ClaudeAICcrSupportSharingEnabled object`

        The Anthropic support access setting for Claude Code sessions was changed for the organization.

        - `type: optional "claude_ai_ccr_support_sharing_enabled"`

          default: claude_ai_ccr_support_sharing_enabled

        - `current_value: optional boolean or null`

          Setting value immediately after this change

        - `previous_value: optional boolean or null`

          Setting value immediately before this change

      - `BatchesDownloadUiVisibility object`

        The batches download UI visibility setting was changed for the organization.

        - `type: optional "batches_download_ui_visibility"`

          default: batches_download_ui_visibility

        - `current_value: optional "all" or "none" or "selected" or "unspecified" or null`

          Setting value immediately after this change

          - `"all"`

          - `"none"`

          - `"selected"`

          - `"unspecified"`

        - `previous_value: optional "all" or "none" or "selected" or "unspecified" or null`

          Setting value immediately before this change

          - `"all"`

          - `"none"`

          - `"selected"`

          - `"unspecified"`

      - `AllowedInviteDomains object`

        The allowed invite domains setting was changed for the organization.

        - `type: optional "allowed_invite_domains"`

          default: allowed_invite_domains

        - `current_value: optional array of string or null`

          Setting value immediately after this change

        - `previous_value: optional array of string or null`

          Setting value immediately before this change

      - `WebSearchAPISettings object`

        The web search API setting was changed for the organization.

        - `type: optional "web_search_api_settings"`

          default: web_search_api_settings

        - `current_value: optional object or null`

          Setting value immediately after this change

          - `domain_filters: object or null`

            Allowed/blocked domain filters shared by web_search and web_fetch tools.

            - `allowed_domains: optional array of string or null`

            - `blocked_domains: optional array of string or null`

          - `is_enabled: boolean`

        - `previous_value: optional object or null`

          Setting value immediately before this change

          - `domain_filters: object or null`

            Allowed/blocked domain filters shared by web_search and web_fetch tools.

            - `allowed_domains: optional array of string or null`

            - `blocked_domains: optional array of string or null`

          - `is_enabled: boolean`

      - `WebFetchAPISettings object`

        The web fetch API setting was changed for the organization.

        - `type: optional "web_fetch_api_settings"`

          default: web_fetch_api_settings

        - `current_value: optional object or null`

          Setting value immediately after this change

          - `domain_filters: object or null`

            Allowed/blocked domain filters shared by web_search and web_fetch tools.

            - `allowed_domains: optional array of string or null`

            - `blocked_domains: optional array of string or null`

          - `is_enabled: boolean`

        - `previous_value: optional object or null`

          Setting value immediately before this change

          - `domain_filters: object or null`

            Allowed/blocked domain filters shared by web_search and web_fetch tools.

            - `allowed_domains: optional array of string or null`

            - `blocked_domains: optional array of string or null`

          - `is_enabled: boolean`

      - `DefaultWorkspaceSettings object`

        The default workspace setting was changed for the organization.

        - `type: optional "default_workspace_settings"`

          default: default_workspace_settings

        - `current_value: optional object or null`

          Setting value immediately after this change

          - `enable_api_keys: optional boolean`

            default: true

        - `previous_value: optional object or null`

          Setting value immediately before this change

          - `enable_api_keys: optional boolean`

            default: true

      - `BatchesDownloadUiEnabledWorkspaceIDs object`

        The batches download UI enabled workspace IDs setting was changed for the organization.

        - `type: optional "batches_download_ui_enabled_workspace_ids"`

          default: batches_download_ui_enabled_workspace_ids

        - `current_value: optional array of string or null`

          Setting value immediately after this change

        - `previous_value: optional array of string or null`

          Setting value immediately before this change

      - `ClaudeCodeManagedSettings object`

        The organization's Claude Code managed settings were changed.

        The settings' contents are not returned: `previous_value` and
        `current_value` are always null. When present, `settings_uuid`,
        `previous_version` and `current_version` identify the settings and
        their version numbers before and after the change.

        - `type: optional "claude_code_managed_settings"`

          default: claude_code_managed_settings

        - `current_value: optional map[unknown] or null`

        - `current_version: optional number or null`

        - `previous_value: optional map[unknown] or null`

        - `previous_version: optional number or null`

        - `settings_uuid: optional string or null`

      - `AccountSessionDurationSeconds object`

        Tracks changes to the enterprise account session duration setting (in seconds).

        - `type: optional "account_session_duration_seconds"`

          default: account_session_duration_seconds

        - `current_value: optional number or null`

          Setting value immediately after this change

        - `previous_value: optional number or null`

          Setting value immediately before this change

      - `VcsConnections object`

        Tracks changes to VCS (GitHub, etc.) organization connections.

        - `type: optional "vcs_connections"`

          default: vcs_connections

        - `current_value: optional array of object or null`

          Setting value immediately after this change

          - `type: "github"`

            Supported Version Control System providers.

          - `org_name: string`

          - `metadata: optional map[string] or null`

          - `org_id: optional string or null`

        - `previous_value: optional array of object or null`

          Setting value immediately before this change

          - `type: "github"`

            Supported Version Control System providers.

          - `org_name: string`

          - `metadata: optional map[string] or null`

          - `org_id: optional string or null`

      - `DisabledAdminRequestTypes object`

        Tracks changes to which admin request types are disabled.

        - `type: optional "disabled_admin_request_types"`

          default: disabled_admin_request_types

        - `current_value: optional array of string or null`

          Setting value immediately after this change

        - `previous_value: optional array of string or null`

          Setting value immediately before this change

      - `MemberUsageDashboardVisible object`

        The member usage dashboard visibility setting was changed for the organization.

        - `type: optional "member_usage_dashboard_visible"`

          default: member_usage_dashboard_visible

        - `current_value: optional boolean or null`

          Setting value immediately after this change

        - `previous_value: optional boolean or null`

          Setting value immediately before this change

      - `SmartReportsEnabled object`

        The setting that turns on Smart Reports (reports on how the organization uses Claude) was changed for the organization.

        - `type: optional "smart_reports_enabled"`

          default: smart_reports_enabled

        - `current_value: optional boolean or null`

          Setting value immediately after this change

        - `previous_value: optional boolean or null`

          Setting value immediately before this change. Null means the setting had not been set for the organization, so the plan default applied.

      - `MemberUsageRingEnabled object`

        The setting that shows members a usage ring in the message box was changed for the organization.

        - `type: optional "member_usage_ring_enabled"`

          default: member_usage_ring_enabled

        - `current_value: optional boolean or null`

          Setting value immediately after this change

        - `previous_value: optional boolean or null`

          Setting value immediately before this change. Null means the setting had not been set for the organization, which reads as off.

      - `BrowserCaptchaAttemptsEnabled object`

        The setting that lets members have Claude try to get through websites' CAPTCHAs and other human checks in its browsers was changed for the organization.

        - `type: optional "browser_captcha_attempts_enabled"`

          default: browser_captcha_attempts_enabled

        - `current_value: optional boolean or null`

          Setting value immediately after this change

        - `previous_value: optional boolean or null`

          Setting value immediately before this change. Null means the setting had not been set for the organization, so the default applied.

      - `BrowserSignInCodeLookupEnabled object`

        The setting that lets members have Claude find one-time sign-in codes and offer them for approval in its browsers was changed for the organization.

        - `type: optional "browser_sign_in_code_lookup_enabled"`

          default: browser_sign_in_code_lookup_enabled

        - `current_value: optional boolean or null`

          Setting value immediately after this change

        - `previous_value: optional boolean or null`

          Setting value immediately before this change. Null means the setting had not been set for the organization, so the default applied.

      - `CodeExecutionNetworkEgressEnabled object`

        The code execution network access setting was changed for the organization.

        - `type: optional "code_execution_network_egress_enabled"`

          default: code_execution_network_egress_enabled

        - `current_value: optional boolean or null`

          Setting value immediately after this change

        - `previous_value: optional boolean or null`

          Setting value immediately before this change

      - `CodeExecutionDomainAllowlistChanged object`

        The code execution domain allowlist setting was changed for the organization.

        - `type: optional "code_execution_domain_allowlist_changed"`

          default: code_execution_domain_allowlist_changed

        - `current_value: optional array of string or null`

          Setting value immediately after this change

        - `previous_value: optional array of string or null`

          Setting value immediately before this change

      - `CodeExecutionDomainAllowlistTemplateChanged object`

        The code execution domain allowlist template setting was changed for the organization.

        - `type: optional "code_execution_domain_allowlist_template_changed"`

          default: code_execution_domain_allowlist_template_changed

        - `current_value: optional "custom" or "full_egress" or "package_managers" or "unspecified" or null`

          Setting value immediately after this change

          - `"custom"`

          - `"full_egress"`

          - `"package_managers"`

          - `"unspecified"`

        - `previous_value: optional "custom" or "full_egress" or "package_managers" or "unspecified" or null`

          Setting value immediately before this change

          - `"custom"`

          - `"full_egress"`

          - `"package_managers"`

          - `"unspecified"`

      - `ChatEnabled object`

        The chat setting was changed for the organization.

        - `type: optional "chat_enabled"`

          default: chat_enabled

        - `current_value: optional boolean or null`

          Setting value immediately after this change

        - `previous_value: optional boolean or null`

          Setting value immediately before this change

      - `ClaudeCodeQuickWebSetupEnabled object`

        The Claude Code quick web setup setting was changed for the organization.

        - `type: optional "claude_code_quick_web_setup_enabled"`

          default: claude_code_quick_web_setup_enabled

        - `current_value: optional boolean or null`

          Setting value immediately after this change

        - `previous_value: optional boolean or null`

          Setting value immediately before this change

      - `ClaudeCodeTeamMemoryMode object`

        The Claude Code team memory mode setting was changed for the organization.

        - `type: optional "claude_code_team_memory_mode"`

          default: claude_code_team_memory_mode

        - `current_value: optional "all_org_members" or "github_repo" or "off" or 2 more or null`

          Setting value immediately after this change

          - `"all_org_members"`

          - `"github_repo"`

          - `"off"`

          - `"specific_groups"`

          - `"unspecified"`

        - `previous_value: optional "all_org_members" or "github_repo" or "off" or 2 more or null`

          Setting value immediately before this change

          - `"all_org_members"`

          - `"github_repo"`

          - `"off"`

          - `"specific_groups"`

          - `"unspecified"`

      - `BrowserExtensionSettings object`

        The browser extension setting was changed for the organization.

        - `type: optional "browser_extension_settings"`

          default: browser_extension_settings

        - `current_value: optional map[unknown] or null`

          Setting value immediately after this change

        - `previous_value: optional map[unknown] or null`

          Setting value immediately before this change

      - `IsDesktopExtensionAllowlistEnabled object`

        The desktop extension allowlist setting was changed for the organization.

        - `type: optional "is_desktop_extension_allowlist_enabled"`

          default: is_desktop_extension_allowlist_enabled

        - `current_value: optional boolean or null`

          Setting value immediately after this change

        - `previous_value: optional boolean or null`

          Setting value immediately before this change

      - `AllowMemberDataExport object`

        The per-member self-serve data export setting was changed for the organization.

        - `type: optional "allow_member_data_export"`

          default: allow_member_data_export

        - `current_value: optional boolean or null`

          Setting value immediately after this change

        - `previous_value: optional boolean or null`

          Setting value immediately before this change

      - `ClaudeAIDesignEnabled object`

        The Claude Design setting was changed for the organization.

        - `type: optional "claude_ai_design_enabled"`

          default: claude_ai_design_enabled

        - `current_value: optional boolean or null`

          Setting value immediately after this change

        - `previous_value: optional boolean or null`

          Setting value immediately before this change

      - `ClaudeScienceEnabled object`

        The setting that turns the standalone Claude Science desktop app on or off for the organization was changed.

        - `type: optional "claude_science_enabled"`

          default: claude_science_enabled

        - `current_value: optional boolean or null`

          Setting value immediately after this change

        - `previous_value: optional boolean or null`

          Setting value immediately before this change

      - `ClaudeScienceMemoryEnabled object`

        The memory setting for the standalone Claude Science desktop app was changed for the organization.

        - `type: optional "claude_science_memory_enabled"`

          default: claude_science_memory_enabled

        - `current_value: optional boolean or null`

          Setting value immediately after this change

        - `previous_value: optional boolean or null`

          Setting value immediately before this change

      - `ClaudeScienceCustomConnectorsEnabled object`

        The custom connectors setting for the standalone Claude Science desktop app was changed for the organization.

        - `type: optional "claude_science_custom_connectors_enabled"`

          default: claude_science_custom_connectors_enabled

        - `current_value: optional boolean or null`

          Setting value immediately after this change

        - `previous_value: optional boolean or null`

          Setting value immediately before this change

      - `ClaudeScienceCustomSkillsEnabled object`

        The custom skills setting for the standalone Claude Science desktop app was changed for the organization.

        - `type: optional "claude_science_custom_skills_enabled"`

          default: claude_science_custom_skills_enabled

        - `current_value: optional boolean or null`

          Setting value immediately after this change

        - `previous_value: optional boolean or null`

          Setting value immediately before this change

      - `ClaudeScienceManagedNetworkAllowlistEnabled object`

        The setting that puts the network allowlist for the standalone Claude Science desktop app under the organization's management, instead of each member managing their own, was changed for the organization.

        - `type: optional "claude_science_managed_network_allowlist_enabled"`

          default: claude_science_managed_network_allowlist_enabled

        - `current_value: optional boolean or null`

          Setting value immediately after this change

        - `previous_value: optional boolean or null`

          Setting value immediately before this change

      - `ClaudeScienceSSHHostsEnabled object`

        The Claude Science SSH hosts setting was changed for the organization.

        - `type: optional "claude_science_ssh_hosts_enabled"`

          default: claude_science_ssh_hosts_enabled

        - `current_value: optional boolean or null`

          Setting value immediately after this change

        - `previous_value: optional boolean or null`

          Setting value immediately before this change

      - `ClaudeScienceModalEnabled object`

        The setting that lets members connect Modal cloud compute in the standalone Claude Science desktop app was changed for the organization.

        - `type: optional "claude_science_modal_enabled"`

          default: claude_science_modal_enabled

        - `current_value: optional boolean or null`

          Setting value immediately after this change

        - `previous_value: optional boolean or null`

          Setting value immediately before this change

      - `ClaudeScienceScientificModelEndpointsEnabled object`

        The scientific model endpoints setting for the standalone Claude Science desktop app was changed for the organization.

        - `type: optional "claude_science_scientific_model_endpoints_enabled"`

          default: claude_science_scientific_model_endpoints_enabled

        - `current_value: optional boolean or null`

          Setting value immediately after this change

        - `previous_value: optional boolean or null`

          Setting value immediately before this change

      - `ClaudeScienceNetworkAllowlistChanged object`

        The hostnames on the organization's network allowlist for the standalone Claude Science desktop app were changed. The allowlist applies to members while the organization manages it.

        - `type: optional "claude_science_network_allowlist_changed"`

          default: claude_science_network_allowlist_changed

        - `current_value: optional array of string or null`

          Setting value immediately after this change: the organization's complete saved allowlist (built-in and custom domains alike) as lowercase hostnames, each optionally prefixed with '*.'. Null means no list is saved (this change reset it), so Claude Science's built-in allowlist applies; an empty list means a list with no domains on it is saved.

        - `previous_value: optional array of string or null`

          Setting value immediately before this change: the organization's complete saved allowlist (built-in and custom domains alike) as lowercase hostnames, each optionally prefixed with '*.'. Null means no list was saved at that point (never saved, or since reset), so Claude Science's built-in allowlist applied; an empty list means a list with no domains on it had been saved.

      - `ClaudeScienceModalWorkspaceAllowlistChanged object`

        The Modal cloud compute workspace allowlist setting for the standalone Claude Science desktop app was changed for the organization.

        - `type: optional "claude_science_modal_workspace_allowlist_changed"`

          default: claude_science_modal_workspace_allowlist_changed

        - `current_value: optional array of string or null`

          Setting value immediately after this change: the Modal workspace names members can connect to. Null or an empty list means any workspace is allowed.

        - `previous_value: optional array of string or null`

          Setting value immediately before this change: the Modal workspace names members could connect to. Null or an empty list means any workspace was allowed.

      - `ClaudeSciencePackageMirrorCondaChannelChanged object`

        The Claude Science package mirror setting for the conda channel was changed for the organization.

        - `type: optional "claude_science_package_mirror_conda_channel_changed"`

          default: claude_science_package_mirror_conda_channel_changed

        - `current_value: optional string or null`

          Setting value immediately after this change: the HTTPS URL of the organization's conda channel mirror, as saved (scheme, host, any non-default port, and path; the setting does not accept a username or password, a query string or a fragment in the URL). Null means none is set.

        - `previous_value: optional string or null`

          Setting value immediately before this change: the HTTPS URL of the organization's conda channel mirror, as saved (scheme, host, any non-default port, and path; the setting does not accept a username or password, a query string or a fragment in the URL). Null means none was set.

      - `ClaudeSciencePackageMirrorPipIndexChanged object`

        The Claude Science package mirror setting for the Python package index was changed for the organization.

        - `type: optional "claude_science_package_mirror_pip_index_changed"`

          default: claude_science_package_mirror_pip_index_changed

        - `current_value: optional string or null`

          Setting value immediately after this change: the HTTPS URL of the organization's Python (pip) package index mirror, as saved (scheme, host, any non-default port, and path; the setting does not accept a username or password, a query string or a fragment in the URL). Null means none is set.

        - `previous_value: optional string or null`

          Setting value immediately before this change: the HTTPS URL of the organization's Python (pip) package index mirror, as saved (scheme, host, any non-default port, and path; the setting does not accept a username or password, a query string or a fragment in the URL). Null means none was set.

      - `ClaudeAISkillPluginsScanningEnabled object`

        The skill and plugin security scanning setting was changed for the organization.

        - `type: optional "claude_ai_skill_plugins_scanning_enabled"`

          default: claude_ai_skill_plugins_scanning_enabled

        - `current_value: optional boolean or null`

          Setting value immediately after this change

        - `previous_value: optional boolean or null`

          Setting value immediately before this change

      - `ArtifactPublishingEnabled object`

        The Artifact publishing setting was changed for the organization.

        - `type: optional "artifact_publishing_enabled"`

          default: artifact_publishing_enabled

        - `current_value: optional boolean or null`

          Setting value immediately after this change

        - `previous_value: optional boolean or null`

          Setting value immediately before this change

      - `ArtifactExternalSharingEnabled object`

        The Artifact external sharing setting was changed for the organization.

        - `type: optional "artifact_external_sharing_enabled"`

          default: artifact_external_sharing_enabled

        - `current_value: optional boolean or null`

          Setting value immediately after this change

        - `previous_value: optional boolean or null`

          Setting value immediately before this change

      - `ArtifactPresenceEnabled object`

        The Artifact presence setting was changed for the organization.

        - `type: optional "artifact_presence_enabled"`

          default: artifact_presence_enabled

        - `current_value: optional boolean or null`

          Setting value immediately after this change

        - `previous_value: optional boolean or null`

          Setting value immediately before this change

      - `ClaudeAISkillSharingEnabled object`

        The Claude.ai skill sharing setting was changed for the organization.

        - `type: optional "claude_ai_skill_sharing_enabled"`

          default: claude_ai_skill_sharing_enabled

        - `current_value: optional boolean or null`

          Setting value immediately after this change

        - `previous_value: optional boolean or null`

          Setting value immediately before this change

      - `ClaudeAISkillSharingOrgEnabled object`

        The Claude.ai organization-wide skill sharing setting was changed for the organization.

        - `type: optional "claude_ai_skill_sharing_org_enabled"`

          default: claude_ai_skill_sharing_org_enabled

        - `current_value: optional boolean or null`

          Setting value immediately after this change

        - `previous_value: optional boolean or null`

          Setting value immediately before this change

      - `ClaudeAISkillSharingGroupEnabled object`

        The Claude.ai group-based skill sharing setting was changed for the organization.

        - `type: optional "claude_ai_skill_sharing_group_enabled"`

          default: claude_ai_skill_sharing_group_enabled

        - `current_value: optional boolean or null`

          Setting value immediately after this change

        - `previous_value: optional boolean or null`

          Setting value immediately before this change

      - `ClaudeAISkillPublishPolicy object`

        The Claude.ai organization skill publish policy was changed for the organization.

        - `type: optional "claude_ai_skill_publish_policy"`

          default: claude_ai_skill_publish_policy

        - `current_value: optional "off" or "open" or "review" or "unspecified" or null`

          Setting value immediately after this change

          - `"off"`

          - `"open"`

          - `"review"`

          - `"unspecified"`

        - `previous_value: optional "off" or "open" or "review" or "unspecified" or null`

          Setting value immediately before this change

          - `"off"`

          - `"open"`

          - `"review"`

          - `"unspecified"`

      - `ClaudeCodeRemoteControlEnabled object`

        The Claude Code remote control setting was changed for the organization.

        - `type: optional "claude_code_remote_control_enabled"`

          default: claude_code_remote_control_enabled

        - `current_value: optional boolean or null`

          Setting value immediately after this change

        - `previous_value: optional boolean or null`

          Setting value immediately before this change

      - `ClaudeCodeRemoteControlDefaultEnabled object`

        The Claude Code remote control auto-enable default was changed for the organization.

        - `type: optional "claude_code_remote_control_default_enabled"`

          default: claude_code_remote_control_default_enabled

        - `current_value: optional boolean or null`

          Setting value immediately after this change

        - `previous_value: optional boolean or null`

          Setting value immediately before this change

      - `ClaudeCodeRoutinesEnabled object`

        The Claude Code routines setting was changed for the organization.

        - `type: optional "claude_code_routines_enabled"`

          default: claude_code_routines_enabled

        - `current_value: optional boolean or null`

          Setting value immediately after this change

        - `previous_value: optional boolean or null`

          Setting value immediately before this change

      - `ClaudeCodeWorkflowsEnabled object`

        The Claude Code Workflows setting was changed for the organization.

        - `type: optional "claude_code_workflows_enabled"`

          default: claude_code_workflows_enabled

        - `current_value: optional boolean or null`

          Setting value immediately after this change

        - `previous_value: optional boolean or null`

          Setting value immediately before this change

      - `FrontierServicesDataUseEnabled object`

        The frontier services data use setting was changed for the organization.

        - `type: optional "frontier_services_data_use_enabled"`

          default: frontier_services_data_use_enabled

        - `current_value: optional boolean or null`

          Setting value immediately after this change

        - `previous_value: optional boolean or null`

          Setting value immediately before this change

      - `LtiCourseProjectsEnabled object`

        The LTI course projects setting was changed for the organization.

        - `type: optional "lti_course_projects_enabled"`

          default: lti_course_projects_enabled

        - `current_value: optional boolean or null`

          Setting value immediately after this change

        - `previous_value: optional boolean or null`

          Setting value immediately before this change

      - `ClaudeAISkillCreationEnabled object`

        The Claude.ai skill creation setting was changed for the organization.

        - `type: optional "claude_ai_skill_creation_enabled"`

          default: claude_ai_skill_creation_enabled

        - `current_value: optional boolean or null`

          Setting value immediately after this change

        - `previous_value: optional boolean or null`

          Setting value immediately before this change

      - `ClaudeCodeGitHubAnalyticsEnabled object`

        The Claude Code GitHub analytics setting was changed for the organization.

        - `type: optional "claude_code_github_analytics_enabled"`

          default: claude_code_github_analytics_enabled

        - `current_value: optional boolean or null`

          Setting value immediately after this change

        - `previous_value: optional boolean or null`

          Setting value immediately before this change

      - `ClaudeCodeHideManagedEnvironments object`

        The Claude Code hide managed environments setting was changed for the organization.

        - `type: optional "claude_code_hide_managed_environments"`

          default: claude_code_hide_managed_environments

        - `current_value: optional boolean or null`

          Setting value immediately after this change

        - `previous_value: optional boolean or null`

          Setting value immediately before this change

      - `ClaudeCodeAllowSessionPoolMoves object`

        The Claude Code allow session pool moves setting was changed for the organization.

        - `type: optional "claude_code_allow_session_pool_moves"`

          default: claude_code_allow_session_pool_moves

        - `current_value: optional boolean or null`

          Setting value immediately after this change

        - `previous_value: optional boolean or null`

          Setting value immediately before this change

      - `ClaudeCodeDisableAnthropicCompute object`

        The Claude Code disable Anthropic compute setting was changed for the organization.

        - `type: optional "claude_code_disable_anthropic_compute"`

          default: claude_code_disable_anthropic_compute

        - `current_value: optional boolean or null`

          Setting value immediately after this change

        - `previous_value: optional boolean or null`

          Setting value immediately before this change

      - `ClaudeCodeMetricsLoggingEnabled object`

        The Claude Code metrics logging setting was changed for the organization.

        - `type: optional "claude_code_metrics_logging_enabled"`

          default: claude_code_metrics_logging_enabled

        - `current_value: optional boolean or null`

          Setting value immediately after this change

        - `previous_value: optional boolean or null`

          Setting value immediately before this change

      - `ClaudeCodeFastModeEnabled object`

        The Claude Code fast mode setting was changed for the organization.

        - `type: optional "claude_code_fast_mode_enabled"`

          default: claude_code_fast_mode_enabled

        - `current_value: optional boolean or null`

          Setting value immediately after this change

        - `previous_value: optional boolean or null`

          Setting value immediately before this change

      - `ClaudeCodeTrustedDevicesRequired object`

        The Claude Code trusted devices setting was changed for the organization.

        - `type: optional "claude_code_trusted_devices_required"`

          default: claude_code_trusted_devices_required

        - `current_value: optional boolean or null`

          Setting value immediately after this change

        - `previous_value: optional boolean or null`

          Setting value immediately before this change

      - `CoworkTrustedDevicesRequired object`

        The Cowork trusted devices enforcement setting was changed for the organization.

        - `type: optional "cowork_trusted_devices_required"`

          default: cowork_trusted_devices_required

        - `current_value: optional boolean or null`

          Setting value immediately after this change

        - `previous_value: optional boolean or null`

          Setting value immediately before this change

      - `InlineVisualizationsEnabled object`

        The inline visualizations setting was changed for the organization.

        - `type: optional "inline_visualizations_enabled"`

          default: inline_visualizations_enabled

        - `current_value: optional boolean or null`

          Setting value immediately after this change

        - `previous_value: optional boolean or null`

          Setting value immediately before this change

      - `OrganizationBannerSettings object`

        The organization banner setting was changed.

        - `type: optional "organization_banner_settings"`

          default: organization_banner_settings

        - `current_value: optional map[unknown] or null`

          Setting value immediately after this change

        - `previous_value: optional map[unknown] or null`

          Setting value immediately before this change

      - `ClaudeInSlackSettings object`

        The Claude in Slack setting was changed for the organization.

        - `type: optional "claude_in_slack_settings"`

          default: claude_in_slack_settings

        - `current_value: optional map[unknown] or null`

          Setting value immediately after this change

        - `previous_value: optional map[unknown] or null`

          Setting value immediately before this change

      - `ClaudeCodeDefaultWorkerEnvironmentID object`

        The Claude Code default worker environment setting was changed for the organization.

        - `type: optional "claude_code_default_worker_environment_id"`

          default: claude_code_default_worker_environment_id

        - `current_value: optional string or null`

          Setting value immediately after this change

        - `previous_value: optional string or null`

          Setting value immediately before this change

      - `ClaudeCodeDefaultWorkerPoolID object`

        The Claude Code default worker pool setting was changed for the organization.

        - `type: optional "claude_code_default_worker_pool_id"`

          default: claude_code_default_worker_pool_id

        - `current_value: optional string or null`

          Setting value immediately after this change

        - `previous_value: optional string or null`

          Setting value immediately before this change

      - `ManagedAgentsEnabled object`

        The managed agents setting was changed for the organization.

        - `type: optional "managed_agents_enabled"`

          default: managed_agents_enabled

        - `current_value: optional boolean or null`

          Setting value immediately after this change

        - `previous_value: optional boolean or null`

          Setting value immediately before this change

      - `ClaudeScienceFeaturedConnectorsDefaultChanged object`

        The organization-wide default for featured connectors in the standalone Claude Science desktop app was changed for the organization.

        - `type: optional "claude_science_featured_connectors_default_changed"`

          default: claude_science_featured_connectors_default_changed

        - `current_value: optional boolean or null`

          Setting value immediately after this change: whether featured connectors not set individually are on for members. Null means no organization-wide default is set (this change removed it), so the plan default applies.

        - `previous_value: optional boolean or null`

          Setting value immediately before this change: whether featured connectors not set individually were on for members. Null means no organization-wide default was set, so the plan default applied.

      - `ClaudeScienceFeaturedConnectorsEnabledListChanged object`

        The list of featured connectors individually turned on for members in the standalone Claude Science desktop app was changed for the organization.

        - `type: optional "claude_science_featured_connectors_enabled_list_changed"`

          default: claude_science_featured_connectors_enabled_list_changed

        - `current_value: optional array of string or null`

          Setting value immediately after this change: the ids of the featured connectors individually turned on. Null or an empty list means none.

        - `previous_value: optional array of string or null`

          Setting value immediately before this change: the ids of the featured connectors individually turned on. Null or an empty list means none.

      - `ClaudeScienceFeaturedConnectorsDisabledListChanged object`

        The list of featured connectors individually turned off for members in the standalone Claude Science desktop app was changed for the organization.

        - `type: optional "claude_science_featured_connectors_disabled_list_changed"`

          default: claude_science_featured_connectors_disabled_list_changed

        - `current_value: optional array of string or null`

          Setting value immediately after this change: the ids of the featured connectors individually turned off. Null or an empty list means none.

        - `previous_value: optional array of string or null`

          Setting value immediately before this change: the ids of the featured connectors individually turned off. Null or an empty list means none.

      - `ClaudeScienceFeaturedSkillsDefaultChanged object`

        The organization-wide default for featured skills in the standalone Claude Science desktop app was changed for the organization.

        - `type: optional "claude_science_featured_skills_default_changed"`

          default: claude_science_featured_skills_default_changed

        - `current_value: optional boolean or null`

          Setting value immediately after this change: whether featured skills not set individually are on for members. Null means no organization-wide default is set (this change removed it), so the plan default applies.

        - `previous_value: optional boolean or null`

          Setting value immediately before this change: whether featured skills not set individually were on for members. Null means no organization-wide default was set, so the plan default applied.

      - `ClaudeScienceFeaturedSkillsEnabledListChanged object`

        The list of featured skills individually turned on for members in the standalone Claude Science desktop app was changed for the organization.

        - `type: optional "claude_science_featured_skills_enabled_list_changed"`

          default: claude_science_featured_skills_enabled_list_changed

        - `current_value: optional array of string or null`

          Setting value immediately after this change: the ids of the featured skills individually turned on. Null or an empty list means none.

        - `previous_value: optional array of string or null`

          Setting value immediately before this change: the ids of the featured skills individually turned on. Null or an empty list means none.

      - `ClaudeScienceFeaturedSkillsDisabledListChanged object`

        The list of featured skills individually turned off for members in the standalone Claude Science desktop app was changed for the organization.

        - `type: optional "claude_science_featured_skills_disabled_list_changed"`

          default: claude_science_featured_skills_disabled_list_changed

        - `current_value: optional array of string or null`

          Setting value immediately after this change: the ids of the featured skills individually turned off. Null or an empty list means none.

        - `previous_value: optional array of string or null`

          Setting value immediately before this change: the ids of the featured skills individually turned off. Null or an empty list means none.

      - `FilesAPIEnabled object`

        The Files API was turned on or off for the organization.

        - `type: optional "files_api_enabled"`

          default: files_api_enabled

        - `current_value: optional boolean or null`

          Setting value immediately after this change

        - `previous_value: optional boolean or null`

          Setting value immediately before this change

      - `SkillsAPIEnabled object`

        The Skills API was turned on or off for the organization.

        - `type: optional "skills_api_enabled"`

          default: skills_api_enabled

        - `current_value: optional boolean or null`

          Setting value immediately after this change

        - `previous_value: optional boolean or null`

          Setting value immediately before this change

      - `PasswordManagerIntegrationEnabled object`

        The password manager integration setting was changed for the organization.

        - `type: optional "password_manager_integration_enabled"`

          default: password_manager_integration_enabled

        - `current_value: optional boolean or null`

          Setting value immediately after this change

        - `previous_value: optional boolean or null`

          Setting value immediately before this change

      - `APIKeyCreationEnabled object`

        The setting that allows members to create new API keys was changed for the organization.

        - `type: optional "api_key_creation_enabled"`

          default: api_key_creation_enabled

        - `current_value: optional boolean or null`

          Setting value immediately after this change

        - `previous_value: optional boolean or null`

          Setting value immediately before this change

      - `KeylessSignInEnabled object`

        The setting that allows members to use the API without an API key, by signing in to an app, was changed for the organization.

        - `type: optional "keyless_sign_in_enabled"`

          default: keyless_sign_in_enabled

        - `current_value: optional boolean or null`

          Setting value immediately after this change

        - `previous_value: optional boolean or null`

          Setting value immediately before this change. Null means the setting had not been set for the organization, so it was on.

      - `ClaudeAcademyInferenceEnabled object`

        The setting that lets members use Claude in Claude Academy was changed for the organization.

        - `type: optional "claude_academy_inference_enabled"`

          default: claude_academy_inference_enabled

        - `current_value: optional boolean or null`

          Setting value immediately after this change

        - `previous_value: optional boolean or null`

          Setting value immediately before this change

      - `ClaudeScienceLocalWorkImportEnabled object`

        The Claude Science setting that lets members access projects, sessions, and artifacts previously saved on their computer under other sign-ins, and add them to their account in the organization, was changed for the organization.

        - `type: optional "claude_science_local_work_import_enabled"`

          default: claude_science_local_work_import_enabled

        - `current_value: optional boolean or null`

          Setting value immediately after this change

        - `previous_value: optional boolean or null`

          Setting value immediately before this change

      - `ClaudeAIProjectSharingEnabled object`

        The Claude.ai project sharing setting (whether members can share projects with new recipients: people, groups, or the whole organization) was changed for the organization.

        - `type: optional "claude_ai_project_sharing_enabled"`

          default: claude_ai_project_sharing_enabled

        - `current_value: optional boolean or null`

          Setting value immediately after this change

        - `previous_value: optional boolean or null`

          Setting value immediately before this change

      - `EmailUpdatesFromAnthropicEnabled object`

        The "Email updates from Anthropic" setting was changed for the organization.

        - `type: optional "email_updates_from_anthropic_enabled"`

          default: email_updates_from_anthropic_enabled

        - `current_value: optional boolean or null`

          Setting value immediately after this change

        - `previous_value: optional boolean or null`

          Setting value immediately before this change. Null means the setting had not been set for the organization, so the default (on) applied.

      - `ClaudeSecurityOverlappingProjectsEnabled object`

        The Claude Security "Overlapping projects" setting (whether more than one project may cover the same code) was changed for the organization.

        - `type: optional "claude_security_overlapping_projects_enabled"`

          default: claude_security_overlapping_projects_enabled

        - `current_value: optional boolean or null`

          Setting value immediately after this change. Null means the setting is not set for the organization, so the default (off) applies.

        - `previous_value: optional boolean or null`

          Setting value immediately before this change. Null means the setting had not been set for the organization, so the default (off) applied.

      - `ArtifactTypeSlidesEnabled object`

        The setting that lets members create Slides, one of Anthropic's built-in Artifact types, was changed for the organization.

        - `type: optional "artifact_type_slides_enabled"`

          default: artifact_type_slides_enabled

        - `current_value: optional boolean or null`

          Setting value immediately after this change

        - `previous_value: optional boolean or null`

          Setting value immediately before this change. Null means the setting had not been set for the organization, so the plan default applied.

      - `ArtifactTypeDesignEnabled object`

        The setting that lets members create Design, one of Anthropic's built-in Artifact types and separate from the Claude Design setting, was changed for the organization.

        - `type: optional "artifact_type_design_enabled"`

          default: artifact_type_design_enabled

        - `current_value: optional boolean or null`

          Setting value immediately after this change

        - `previous_value: optional boolean or null`

          Setting value immediately before this change. Null means the setting had not been set for the organization, so the plan default applied.

      - `ArtifactTypeDesignSystemsEnabled object`

        The setting that lets members create Design systems, one of Anthropic's built-in Artifact types, was changed for the organization.

        - `type: optional "artifact_type_design_systems_enabled"`

          default: artifact_type_design_systems_enabled

        - `current_value: optional boolean or null`

          Setting value immediately after this change

        - `previous_value: optional boolean or null`

          Setting value immediately before this change. Null means the setting had not been set for the organization, so the plan default applied.

      - `ArtifactTypeDocsEnabled object`

        The setting that lets members create Claude Docs, one of Anthropic's built-in Artifact types, was changed for the organization.

        - `type: optional "artifact_type_docs_enabled"`

          default: artifact_type_docs_enabled

        - `current_value: optional boolean or null`

          Setting value immediately after this change

        - `previous_value: optional boolean or null`

          Setting value immediately before this change. Null means the setting had not been set for the organization, so the plan default applied.

      - `ClaudeSecurityCreateProjectsEnabled object`

        The Claude Security "Create projects" setting (whether members may create Claude Security projects) was changed for the organization.

        - `type: optional "claude_security_create_projects_enabled"`

          default: claude_security_create_projects_enabled

        - `current_value: optional boolean or null`

          Setting value immediately after this change. Null means the setting is not set, so its default applies.

        - `previous_value: optional boolean or null`

          Setting value immediately before this change. Null means the setting was not set, so its default applied.

      - `ClaudeSecurityViewAllProjectsEnabled object`

        The Claude Security "View all projects" setting (whether members may open every project in their workspace, including archived projects and projects not shared with them) was changed for the organization.

        - `type: optional "claude_security_view_all_projects_enabled"`

          default: claude_security_view_all_projects_enabled

        - `current_value: optional boolean or null`

          Setting value immediately after this change. Null means the setting is not set, so its default applies.

        - `previous_value: optional boolean or null`

          Setting value immediately before this change. Null means the setting was not set, so its default applied.

      - `ClaudeSecurityTriageAllProjectsEnabled object`

        The Claude Security "Triage all projects" setting (whether members who have "View all projects" may also triage findings in every project in their workspace, except archived projects) was changed for the organization.

        - `type: optional "claude_security_triage_all_projects_enabled"`

          default: claude_security_triage_all_projects_enabled

        - `current_value: optional boolean or null`

          Setting value immediately after this change. Null means the setting is not set, so its default applies.

        - `previous_value: optional boolean or null`

          Setting value immediately before this change. Null means the setting was not set, so its default applied.

      - `ArtifactTypeMotionEnabled object`

        The setting that lets members create Motion, one of Anthropic's built-in Artifact types, was changed for the organization.

        - `type: optional "artifact_type_motion_enabled"`

          default: artifact_type_motion_enabled

        - `current_value: optional boolean or null`

          Setting value immediately after this change

        - `previous_value: optional boolean or null`

          Setting value immediately before this change. Null means the setting had not been set for the organization, so the plan default applied.

      - `ClaudeAIChatOrgSharingEnabled object`

        The Claude.ai setting that lets members share a chat with everyone in the organization was changed for the organization.

        - `type: optional "claude_ai_chat_org_sharing_enabled"`

          default: claude_ai_chat_org_sharing_enabled

        - `current_value: optional boolean or null`

          Setting value immediately after this change

        - `previous_value: optional boolean or null`

          Setting value immediately before this change. Null means the setting had not been set for the organization, so the default (on) applied.

      - `ArtifactTypeDashboardsEnabled object`

        The setting that lets members create Dashboards, one of Anthropic's built-in Artifact types, was changed for the organization.

        - `type: optional "artifact_type_dashboards_enabled"`

          default: artifact_type_dashboards_enabled

        - `current_value: optional boolean or null`

          Setting value immediately after this change

        - `previous_value: optional boolean or null`

          Setting value immediately before this change. Null means the setting had not been set for the organization, so the plan default applied.

      - `BuiltInBrowserDataImportEnabled object`

        The setting that lets members import cookies and site data from other browsers into the Claude desktop app's built-in browser was changed for the organization.

        - `type: optional "built_in_browser_data_import_enabled"`

          default: built_in_browser_data_import_enabled

        - `current_value: optional boolean or null`

          Setting value immediately after this change

        - `previous_value: optional boolean or null`

          Setting value immediately before this change. Null means the setting was not set, so its default applied.

      - `ArtifactParentOrganizationInvitesEnabled object`

        The setting that allows email invitations to an artifact for people in other organizations under the same parent organization was changed for the organization.

        - `type: optional "artifact_parent_organization_invites_enabled"`

          default: artifact_parent_organization_invites_enabled

        - `current_value: optional boolean or null`

          Setting value immediately after this change

        - `previous_value: optional boolean or null`

          Setting value immediately before this change. Null means the setting had not been set for the organization, so it was off.

      - `ClaudeScienceAutoModeEnabled object`

        The setting that lets members use auto mode in the standalone Claude Science desktop app was changed for the organization. In auto mode, Claude approves its own actions instead of asking the member to approve each one.

        - `type: optional "claude_science_auto_mode_enabled"`

          default: claude_science_auto_mode_enabled

        - `current_value: optional boolean or null`

          Setting value immediately after this change

        - `previous_value: optional boolean or null`

          Setting value immediately before this change

      - `ConnectorRequestsOptedIn object`

        The organization's opt-in to connector requests, which lets members ask the organization's owners to add a connector, was changed. The "Let members request connectors" switch sets it the first time it is turned on; turning that switch off, or on again, is recorded as a `disabled_admin_request_types` change (`enable_connector` joins or leaves the list).

        - `type: optional "connector_requests_opted_in"`

          default: connector_requests_opted_in

        - `current_value: optional boolean or null`

          Setting value immediately after this change

        - `previous_value: optional boolean or null`

          Setting value immediately before this change. Null means the organization had never opted in or out.

      - `ProductFeedbackEnabled object`

        The setting that lets members share product feedback with Anthropic was changed for the organization.

        - `type: optional "product_feedback_enabled"`

          default: product_feedback_enabled

        - `current_value: optional boolean or null`

          Setting value immediately after this change

        - `previous_value: optional boolean or null`

          Setting value immediately before this change. Null means the setting had not been set for the organization.

      - `ClaudeSecurityManageAllProjectsEnabled object`

        The Claude Security "Manage all projects" setting (whether members who have "Triage all projects" may also manage every project in their workspace, including archived projects and projects not shared with them, and change any project's owner) was changed for the organization.

        - `type: optional "claude_security_manage_all_projects_enabled"`

          default: claude_security_manage_all_projects_enabled

        - `current_value: optional boolean or null`

          Setting value immediately after this change. Null means the setting is not set, so its default applies.

        - `previous_value: optional boolean or null`

          Setting value immediately before this change. Null means the setting was not set, so its default applied.

      - `ArtifactOrganizationWideSharingEnabled object`

        The artifact organization-wide sharing setting was changed for the organization.

        - `type: optional "artifact_organization_wide_sharing_enabled"`

          default: artifact_organization_wide_sharing_enabled

        - `current_value: optional boolean or null`

          Setting value immediately after this change

        - `previous_value: optional boolean or null`

          Setting value immediately before this change. Null means the setting had not been set for the organization, so the plan default applied.

      - `ArtifactOutsideOrganizationInvitesEnabled object`

        The setting that allows email invitations to an artifact for people outside the organization was changed for the organization.

        - `type: optional "artifact_outside_organization_invites_enabled"`

          default: artifact_outside_organization_invites_enabled

        - `current_value: optional boolean or null`

          Setting value immediately after this change

        - `previous_value: optional boolean or null`

          Setting value immediately before this change. Null means the setting had not been set for the organization, so the plan default applied.

      - `ClaudeDuetProactiveUsageCreditsEnabled object`

        The setting that lets Claude Duet's scheduled morning briefs and check-ins use usage credits when a member is at a usage limit was changed.

        - `type: optional "claude_duet_proactive_usage_credits_enabled"`

          default: claude_duet_proactive_usage_credits_enabled

        - `current_value: optional boolean or null`

          Setting value immediately after this change

        - `previous_value: optional boolean or null`

          Setting value immediately before this change. Null means the setting had not been set for the organization, so the organization's default applied.

      - `ArtifactPublicBrowsingEnabled object`

        The setting that lets members browse public artifacts and their creators in Explore was changed for the organization.

        - `type: optional "artifact_public_browsing_enabled"`

          default: artifact_public_browsing_enabled

        - `current_value: optional boolean or null`

          Setting value immediately after this change

        - `previous_value: optional boolean or null`

          Setting value immediately before this change. Null means the setting had not been set for the organization, so the plan default applied.

      - `ArtifactSharedBrowsingEnabled object`

        The setting that lets members browse a list of the artifacts shared across the organization was changed for the organization.

        - `type: optional "artifact_shared_browsing_enabled"`

          default: artifact_shared_browsing_enabled

        - `current_value: optional boolean or null`

          Setting value immediately after this change

        - `previous_value: optional boolean or null`

          Setting value immediately before this change. Null means the setting had not been set for the organization, so the plan default applied.

      - `ArtifactListedByDefaultEnabled object`

        The setting that lists artifacts shared across the organization by default was changed for the organization.

        - `type: optional "artifact_listed_by_default_enabled"`

          default: artifact_listed_by_default_enabled

        - `current_value: optional boolean or null`

          Setting value immediately after this change

        - `previous_value: optional boolean or null`

          Setting value immediately before this change. Null means the setting had not been set for the organization, so the plan default applied.

      - `ArtifactBadgesEnabled object`

        The Achievements setting, which shows members achievements and rankings for the artifacts shared across the organization, was changed for the organization.

        - `type: optional "artifact_badges_enabled"`

          default: artifact_badges_enabled

        - `current_value: optional boolean or null`

          Setting value immediately after this change

        - `previous_value: optional boolean or null`

          Setting value immediately before this change. Null means the setting had not been set for the organization, so the plan default applied.

      - `ArtifactListedByDefaultSince object`

        The time from which artifacts shared across the organization are listed by default was changed for the organization.

        - `type: optional "artifact_listed_by_default_since"`

          default: artifact_listed_by_default_since

        - `current_value: optional string or null`

          The time immediately after this change. Artifacts created before it are not listed by default, and 1970-01-01T00:00:00Z covers all of them.

          format: date-time

        - `previous_value: optional string or null`

          The time immediately before this change. Null means none had been set.

          format: date-time

      - `ArtifactPersonalizedRecommendationsEnabled object`

        The setting that recommends artifacts shared across the organization to each member was changed for the organization.

        - `type: optional "artifact_personalized_recommendations_enabled"`

          default: artifact_personalized_recommendations_enabled

        - `current_value: optional boolean or null`

          Setting value immediately after this change

        - `previous_value: optional boolean or null`

          Setting value immediately before this change. Null means the setting had not been set for the organization, so the plan default applied.

      - `ClaudeDesktopAutoUpdatesDisabled object`

        The Claude Desktop "Auto-updates" setting (whether the app downloads and installs new versions on its own) was changed for the organization.

        - `type: optional "claude_desktop_auto_updates_disabled"`

          default: claude_desktop_auto_updates_disabled

        - `current_value: optional boolean or null`

          Setting value immediately after this change: true means "Auto-updates" is off; false or null means it is on.

        - `previous_value: optional boolean or null`

          Setting value immediately before this change: true means "Auto-updates" was off; false or null means it was on.

      - `ClaudeDesktopLocalMcpServersDisabled object`

        The Claude Desktop "Allow local MCP servers" setting (whether members may add MCP servers that run on their computer) was changed for the organization.

        - `type: optional "claude_desktop_local_mcp_servers_disabled"`

          default: claude_desktop_local_mcp_servers_disabled

        - `current_value: optional boolean or null`

          Setting value immediately after this change: true means "Allow local MCP servers" is off; false or null means it is on.

        - `previous_value: optional boolean or null`

          Setting value immediately before this change: true means "Allow local MCP servers" was off; false or null means it was on.

      - `ClaudeDesktopExtensionsBlocked object`

        The Claude Desktop option "Block all desktop extensions" (which blocks every desktop extension, even those on the organization's desktop extension allowlist) was chosen or cleared for the organization.

        - `type: optional "claude_desktop_extensions_blocked"`

          default: claude_desktop_extensions_blocked

        - `current_value: optional boolean or null`

          Setting value immediately after this change: true means "Block all desktop extensions" is chosen; false or null means it is not.

        - `previous_value: optional boolean or null`

          Setting value immediately before this change: true means "Block all desktop extensions" was chosen; false or null means it was not.

      - `ClaudeDesktopExtensionDirectoryHidden object`

        The setting that hides the extension directory in members' Claude Desktop apps was changed for the organization, either by the "Block all desktop extensions" option, which also hides the directory, or by the "Show extension directory" switch.

        - `type: optional "claude_desktop_extension_directory_hidden"`

          default: claude_desktop_extension_directory_hidden

        - `current_value: optional boolean or null`

          Setting value immediately after this change: true means this setting hides the extension directory; false or null means it does not.

        - `previous_value: optional boolean or null`

          Setting value immediately before this change: true means this setting hid the extension directory; false or null means it did not.

      - `ClaudeDesktopWorkspaceFoldersDisabled object`

        The Claude Desktop "Allow workspace folders" setting (whether members may open folders on their computer in the app) was changed for the organization.

        - `type: optional "claude_desktop_workspace_folders_disabled"`

          default: claude_desktop_workspace_folders_disabled

        - `current_value: optional boolean or null`

          Setting value immediately after this change: true means "Allow workspace folders" is off; false or null means it is on.

        - `previous_value: optional boolean or null`

          Setting value immediately before this change: true means "Allow workspace folders" was off; false or null means it was on.

      - `ClaudeDesktopWorkspaceFoldersLimited object`

        The Claude Desktop choice between "Allow all folders" and "Allow only the folders on the list", under "Allow workspace folders", was changed for the organization.

        - `type: optional "claude_desktop_workspace_folders_limited"`

          default: claude_desktop_workspace_folders_limited

        - `current_value: optional boolean or null`

          Setting value immediately after this change: true means "Allow only the folders on the list" is chosen; false or null means "Allow all folders" is. Neither applies while "Allow workspace folders" is off.

        - `previous_value: optional boolean or null`

          Setting value immediately before this change: true means "Allow only the folders on the list" was chosen; false or null means "Allow all folders" was. Neither applied while "Allow workspace folders" was off.

      - `ClaudeDesktopAllowedFoldersChanged object`

        The Claude Desktop folder lists for "Allow only the folders on the list" were changed for the organization. The folder counts can stay the same, for example when one folder replaces another or a folder is made read-only.

        - `type: optional "claude_desktop_allowed_folders_changed"`

          default: claude_desktop_allowed_folders_changed

        - `current_value: optional object or null`

          The lists immediately after this change. Always set.

          - `mac_and_linux_all_folders: optional boolean or null`

            True means "All folders" is chosen for Mac and Linux, so that list limits nothing; false means the list applies. Always set.

          - `mac_and_linux_folder_count: optional number or null`

            Number of folders on the Mac and Linux list; 0 means "No folders" is chosen. Null or absent exactly when mac_and_linux_all_folders is true.

          - `windows_all_folders: optional boolean or null`

            True means "All folders" is chosen for Windows, so that list limits nothing; false means the list applies. Always set.

          - `windows_folder_count: optional number or null`

            Number of folders on the Windows list; 0 means "No folders" is chosen. Null or absent exactly when windows_all_folders is true.

        - `previous_value: optional object or null`

          The lists immediately before this change. Null if no lists were saved before, if the earlier lists could not be read, or if another save of the lists happened at the same time. In the last two cases, the entry may record no real change.

          - `mac_and_linux_all_folders: optional boolean or null`

            True means "All folders" is chosen for Mac and Linux, so that list limits nothing; false means the list applies. Always set.

          - `mac_and_linux_folder_count: optional number or null`

            Number of folders on the Mac and Linux list; 0 means "No folders" is chosen. Null or absent exactly when mac_and_linux_all_folders is true.

          - `windows_all_folders: optional boolean or null`

            True means "All folders" is chosen for Windows, so that list limits nothing; false means the list applies. Always set.

          - `windows_folder_count: optional number or null`

            Number of folders on the Windows list; 0 means "No folders" is chosen. Null or absent exactly when windows_all_folders is true.

      - `ClaudeDesktopOrganizationRequired object`

        The "Require this organization in Claude Desktop" setting (whether members who also belong to another organization must switch to this one in Claude Desktop) was changed for the organization.

        - `type: optional "claude_desktop_organization_required"`

          default: claude_desktop_organization_required

        - `current_value: optional boolean or null`

          Setting value immediately after this change. Null means the setting is no longer set for the organization, so it is off.

        - `previous_value: optional boolean or null`

          Setting value immediately before this change. Null means the setting had not been set for the organization, so it was off.

      - `ClaudeComputerUseEnabled object`

        The "Computer use" setting (whether members whose role allows it may let Claude see the screen and use the mouse and keyboard of their own computer) was changed for the organization.

        - `type: optional "claude_computer_use_enabled"`

          default: claude_computer_use_enabled

        - `current_value: optional boolean or null`

          Setting value immediately after this change. Always set.

        - `previous_value: optional boolean or null`

          Setting value immediately before this change. Null means the setting had not been set for the organization, so the plan default applied.

      - `ClaudeComputerUseDeniedAppsChanged object`

        The organization's list of denied apps for computer use (while in use, the apps on members' computers that Claude cannot ask to use) was changed. The entry gives only the number of app IDs (one app can have several), never the IDs or what was added or removed: the number can stay the same.

        - `type: optional "claude_computer_use_denied_apps_changed"`

          default: claude_computer_use_denied_apps_changed

        - `current_value: optional number or null`

          Number of app IDs on the list immediately after this change. 0 means the list was cleared. Always set.

        - `previous_value: optional number or null`

          Number of app IDs on the list immediately before this change. 0 means the organization had no list. Null means the stored list could not be read.

      - `ClaudeComputerUseAllowedAppsChanged object`

        The organization's list of allowed apps for computer use (while in use, the only apps on members' computers that Claude can ask to use) was changed. The entry gives only the number of app IDs (one app can have several), never the IDs or what was added or removed: the number can stay the same.

        - `type: optional "claude_computer_use_allowed_apps_changed"`

          default: claude_computer_use_allowed_apps_changed

        - `current_value: optional number or null`

          Number of app IDs on the list immediately after this change. 0 means the list allows no app. Always set.

        - `previous_value: optional number or null`

          Number of app IDs on the list immediately before this change. Null means no list had been saved, or the stored list could not be read.

      - `ClaudeComputerUseAppListMode object`

        The choice of which app list applies to computer use was changed for the organization. Changing it keeps both lists.

        - `type: optional "claude_computer_use_app_list_mode"`

          default: claude_computer_use_app_list_mode

        - `current_value: optional "allowed_apps" or "denied_apps" or "unspecified" or null`

          The saved choice immediately after this change. Always set.

          - `"allowed_apps"`

          - `"denied_apps"`

          - `"unspecified"`

        - `previous_value: optional "allowed_apps" or "denied_apps" or "unspecified" or null`

          The saved choice immediately before this change. Null means no choice had been saved, or it could not be read.

          - `"allowed_apps"`

          - `"denied_apps"`

          - `"unspecified"`

      - `ComputerAccessEnabled object`

        The "Computer access" setting (whether members whose role allows it may let Claude reach the files, apps, and browser on their own computer from scheduled tasks, Claude on the web, or Claude for iOS and Android) was changed for the organization.

        - `type: optional "computer_access_enabled"`

          default: computer_access_enabled

        - `current_value: optional boolean or null`

          Setting value immediately after this change. Null means the saved value was cleared, so the organization's default applies again.

        - `previous_value: optional boolean or null`

          Setting value immediately before this change. Null means the setting had no saved value, so the organization's default applied.

      - `AskYourOrgEnabled object`

        The "Ask your org" setting, which lets members search across the organization's connected sources, was changed for the organization.

        - `type: optional "ask_your_org_enabled"`

          default: ask_your_org_enabled

        - `current_value: optional boolean or null`

          Setting value immediately after this change

        - `previous_value: optional boolean or null`

          Setting value immediately before this change. Null means the setting had not been set for the organization.

      - `ManagedMobileAppsEnabled object`

        The organization's "Mobile app restriction" setting was changed to allow or block Claude for Intune.

        - `type: optional "managed_mobile_apps_enabled"`

          default: managed_mobile_apps_enabled

        - `current_value: optional boolean or null`

          Setting value immediately after this change. False means the setting blocks Claude for Intune (option "Block all mobile apps"). True or null means it does not (options "No restriction" and "Block unmanaged apps").

        - `previous_value: optional boolean or null`

          Setting value immediately before this change. Null means the value had never been saved, which has the same effect as true.

      - `PublicMobileAppsEnabled object`

        The organization's "Mobile app restriction" setting was changed to allow or block Claude's mobile apps other than Claude for Intune, such as Claude for iOS and Claude for Android.

        - `type: optional "public_mobile_apps_enabled"`

          default: public_mobile_apps_enabled

        - `current_value: optional boolean or null`

          Setting value immediately after this change. False means the setting blocks Claude's mobile apps other than Claude for Intune, such as Claude for iOS and Claude for Android (options "Block unmanaged apps" and "Block all mobile apps"). True or null means it does not (option "No restriction").

        - `previous_value: optional boolean or null`

          Setting value immediately before this change. Null means the value had never been saved, which has the same effect as true.

      - `ClaudeForAppleWatchEnabled object`

        The setting that turns Claude for Apple Watch on or off for the organization was changed.

        - `type: optional "claude_for_apple_watch_enabled"`

          default: claude_for_apple_watch_enabled

        - `current_value: optional boolean or null`

          Setting value immediately after this change

        - `previous_value: optional boolean or null`

          Setting value immediately before this change. Null means the setting had not been set for the organization, so the plan default applied.

      - `ArtifactTypeWhiteboardEnabled object`

        The setting that lets members create Whiteboards, one of Anthropic's built-in Artifact types, was changed for the organization.

        - `type: optional "artifact_type_whiteboard_enabled"`

          default: artifact_type_whiteboard_enabled

        - `current_value: optional boolean or null`

          Setting value immediately after this change

        - `previous_value: optional boolean or null`

          Setting value immediately before this change. Null means the setting had not been set for the organization, so the plan default applied.

      - `ArtifactTypeSheetsEnabled object`

        The setting that lets members create Sheets, one of Anthropic's built-in Artifact types, was changed for the organization.

        - `type: optional "artifact_type_sheets_enabled"`

          default: artifact_type_sheets_enabled

        - `current_value: optional boolean or null`

          Setting value immediately after this change

        - `previous_value: optional boolean or null`

          Setting value immediately before this change. Null means the setting had not been set for the organization, so the plan default applied.

      - `ClaudeDataLiveSharingEnabled object`

        The Claude Data live sharing setting, which lets a member show an artifact's viewers results from the member's own connection, was changed for the organization.

        - `type: optional "claude_data_live_sharing_enabled"`

          default: claude_data_live_sharing_enabled

        - `current_value: optional boolean or null`

          Setting value immediately after this change

        - `previous_value: optional boolean or null`

          Setting value immediately before this change. Null means the setting had not been set for the organization, so its default applied.

      - `ClaudeDataCertifiedQueriesEnabled object`

        The Claude Data certified queries setting, which lets members mark queries as trusted for Claude to reuse, was changed for the organization.

        - `type: optional "claude_data_certified_queries_enabled"`

          default: claude_data_certified_queries_enabled

        - `current_value: optional boolean or null`

          Setting value immediately after this change

        - `previous_value: optional boolean or null`

          Setting value immediately before this change. Null means the setting had not been set for the organization, so its default applied.

      - `ClaudeDataCertifiedQueriesPluginID object`

        The plugin that holds the organization's Claude Data certified queries was chosen, changed or cleared.

        - `type: optional "claude_data_certified_queries_plugin_id"`

          default: claude_data_certified_queries_plugin_id

        - `current_value: optional string or null`

          Tagged ID of the plugin chosen immediately after this change. Null means the choice was cleared.

        - `previous_value: optional string or null`

          Tagged ID of the plugin chosen immediately before this change. Null means no plugin had been chosen, or its ID had not been recorded.

      - `OrganizationInstructions object`

        The organization instructions, standing instructions for Claude that apply to every member, were added, edited or cleared. This entry shows only whether instructions were saved, never their text.

        - `type: optional "organization_instructions"`

          default: organization_instructions

        - `current_value: optional boolean or null`

          True if the organization has instructions saved immediately after this change. Read with previous_value: false then true means that instructions were added, true then true that their text was edited, and true then false that they were cleared.

        - `previous_value: optional boolean or null`

          True if the organization had instructions saved immediately before this change

      - `ConnectorFileUploadsEnabled object`

        The setting that lets members send files to connectors was changed for the organization.

        - `type: optional "connector_file_uploads_enabled"`

          default: connector_file_uploads_enabled

        - `current_value: optional boolean or null`

          Setting value immediately after this change

        - `previous_value: optional boolean or null`

          Setting value immediately before this change. Null means the setting had not been set for the organization, so the plan default applied.

      - `ConnectorFileDownloadsEnabled object`

        The setting that lets members get files from connectors was changed for the organization.

        - `type: optional "connector_file_downloads_enabled"`

          default: connector_file_downloads_enabled

        - `current_value: optional boolean or null`

          Setting value immediately after this change

        - `previous_value: optional boolean or null`

          Setting value immediately before this change. Null means the setting had not been set for the organization, so the plan default applied.

      - `SkillsOverMcpEnabled object`

        The Skills over MCP setting, which lets members use the skills that connectors serve, was changed for the organization.

        - `type: optional "skills_over_mcp_enabled"`

          default: skills_over_mcp_enabled

        - `current_value: optional boolean or null`

          Setting value immediately after this change

        - `previous_value: optional boolean or null`

          Setting value immediately before this change. Null means the setting had not been set for the organization, so the default applied.

      - `ArtifactInstallAsAppEnabled object`

        The setting that lets members install artifacts as apps in Claude Desktop was changed for the organization.

        - `type: optional "artifact_install_as_app_enabled"`

          default: artifact_install_as_app_enabled

        - `current_value: optional boolean or null`

          Setting value immediately after this change

        - `previous_value: optional boolean or null`

          Setting value immediately before this change. Null means the setting had not been set for the organization, so the plan default applied.

      - `ArtifactAppPermissionsEnabled object`

        The setting that lets installed artifact apps ask members for desktop features, such as notifications and keyboard shortcuts, was changed for the organization.

        - `type: optional "artifact_app_permissions_enabled"`

          default: artifact_app_permissions_enabled

        - `current_value: optional boolean or null`

          Setting value immediately after this change

        - `previous_value: optional boolean or null`

          Setting value immediately before this change. Null means the setting had not been set for the organization, so the plan default applied.

      - `ArtifactAppFullAccessEnabled object`

        The setting that lets installed artifact apps ask members for full access to their computer was changed for the organization.

        - `type: optional "artifact_app_full_access_enabled"`

          default: artifact_app_full_access_enabled

        - `current_value: optional boolean or null`

          Setting value immediately after this change

        - `previous_value: optional boolean or null`

          Setting value immediately before this change. Null means the setting had not been set for the organization, so the plan default applied.

      - `CoworkLiveArtifactsEnabled object`

        The "Live Artifacts in Cowork" setting (whether members may use and share the pages Cowork saves on their computer) was changed for the organization.

        - `type: optional "cowork_live_artifacts_enabled"`

          default: cowork_live_artifacts_enabled

        - `current_value: optional boolean or null`

          Setting value immediately after this change

        - `previous_value: optional boolean or null`

          Setting value immediately before this change. Null means the setting had not been set for the organization.

      - `CoworkAutoModeByDefaultEnabled object`

        The "Start new tasks in 'Automatically approve' mode" setting was changed for the organization. While it is off, new tasks don't start in that mode by default. While it is on or not set, Anthropic's default applies.

        - `type: optional "cowork_auto_mode_by_default_enabled"`

          default: cowork_auto_mode_by_default_enabled

        - `current_value: optional boolean or null`

          Setting value immediately after this change

        - `previous_value: optional boolean or null`

          Setting value immediately before this change. Null means the setting had not been set for the organization.

      - `CoordinatedProjectsEnabled object`

        The "Project coordinator" setting (whether members may work in projects that Claude coordinates, those whose `is_coordinated` is true) was changed for the organization.

        - `type: optional "coordinated_projects_enabled"`

          default: coordinated_projects_enabled

        - `current_value: optional boolean or null`

          Setting value immediately after this change

        - `previous_value: optional boolean or null`

          Setting value immediately before this change. Null means the setting had not been set for the organization, so the plan default applied.

      - `ClaudeScienceLocalExecutionEnabled object`

        The setting that lets members have Claude Science run code on their own computer, in the Claude desktop app's virtual machine, was changed for the organization.

        - `type: optional "claude_science_local_execution_enabled"`

          default: claude_science_local_execution_enabled

        - `current_value: optional boolean or null`

          Setting value immediately after this change

        - `previous_value: optional boolean or null`

          Setting value immediately before this change

      - `ClaudeScienceCloudExecutionDisabled object`

        The setting that keeps Claude Science from running code in Anthropic-hosted cloud environments was changed for the organization.

        - `type: optional "claude_science_cloud_execution_disabled"`

          default: claude_science_cloud_execution_disabled

        - `current_value: optional boolean or null`

          Setting value immediately after this change

        - `previous_value: optional boolean or null`

          Setting value immediately before this change. Null means the setting had not been set for the organization, so it did not restrict Claude Science.

      - `ClaudeScienceAutoReviewEnabled object`

        The setting that lets members turn on Claude Science auto-review was changed for the organization.

        - `type: optional "claude_science_auto_review_enabled"`

          default: claude_science_auto_review_enabled

        - `current_value: optional boolean or null`

          Setting value immediately after this change

        - `previous_value: optional boolean or null`

          Setting value immediately before this change. Null means the setting had not been set for the organization, so the default applied.

      - `ClaudeScienceSavedWorkImportEnabled object`

        The setting that lets members add Claude Science app work saved on their computer to Claude was changed for the organization.

        - `type: optional "claude_science_saved_work_import_enabled"`

          default: claude_science_saved_work_import_enabled

        - `current_value: optional boolean or null`

          Setting value immediately after this change

        - `previous_value: optional boolean or null`

          Setting value immediately before this change

      - `PluginListedWebRequestsEnabled object`

        The "Allow plugin-listed web requests" setting, which lets plugins make the web requests they list, was changed for the organization.

        - `type: optional "plugin_listed_web_requests_enabled"`

          default: plugin_listed_web_requests_enabled

        - `current_value: optional boolean or null`

          Setting value immediately after this change

        - `previous_value: optional boolean or null`

          Setting value immediately before this change. Null means the setting had not been set for the organization, so the default (off) applied.

      - `MemberChatAPIKeysEnabled object`

        The setting that lets members save their own API keys for the sites that plugins use in their chats was changed for the organization.

        - `type: optional "member_chat_api_keys_enabled"`

          default: member_chat_api_keys_enabled

        - `current_value: optional boolean or null`

          Setting value immediately after this change

        - `previous_value: optional boolean or null`

          Setting value immediately before this change. Null means the setting had not been set for the organization, so the organization's default applied.

      - `ClaudeCodePersonalEnvironmentsDisabled object`

        The Claude Code setting that stops members from creating personal Anthropic-hosted environments was changed for the organization.

        - `type: optional "claude_code_personal_environments_disabled"`

          default: claude_code_personal_environments_disabled

        - `current_value: optional boolean or null`

          Setting value immediately after this change

        - `previous_value: optional boolean or null`

          Setting value immediately before this change

      - `ClaudeCodeSelfHostedEnvironmentsEnabled object`

        The Claude Code self-hosted environments setting was changed for the organization.

        - `type: optional "claude_code_self_hosted_environments_enabled"`

          default: claude_code_self_hosted_environments_enabled

        - `current_value: optional boolean or null`

          Setting value immediately after this change

        - `previous_value: optional boolean or null`

          Setting value immediately before this change. Null or absent means the setting had not been set for the organization, so the default (off) applied.

      - `ClaudeCodeMcpEventsEnabled object`

        The setting that lets members have Claude Code watch MCP servers for events and act on them was changed for the organization.

        - `type: optional "claude_code_mcp_events_enabled"`

          default: claude_code_mcp_events_enabled

        - `current_value: optional boolean or null`

          Setting value immediately after this change

        - `previous_value: optional boolean or null`

          Setting value immediately before this change. Null means the setting had not been set for the organization, so the default applied.

      - `ClaudeCodeDesktopMobileSimulatorsEnabled object`

        The setting that lets members, and Claude on their behalf, use mobile simulators in Claude Code Desktop was changed for the organization.

        - `type: optional "claude_code_desktop_mobile_simulators_enabled"`

          default: claude_code_desktop_mobile_simulators_enabled

        - `current_value: optional boolean or null`

          Setting value immediately after this change

        - `previous_value: optional boolean or null`

          Setting value immediately before this change. Null means the setting had no saved value, so the organization's default applied.

      - `ArtifactConnectorsEnabled object`

        The setting that lets artifacts use connectors was changed for the organization.

        - `type: optional "artifact_connectors_enabled"`

          default: artifact_connectors_enabled

        - `current_value: optional boolean or null`

          Setting value immediately after this change

        - `previous_value: optional boolean or null`

          Setting value immediately before this change. Null means the setting had not been set for the organization, so its default applied.

      - `ThirdPartyInteractiveContentEnabled object`

        The setting that lets Claude display maps, images and other visual content from third-party services was changed for the organization.

        - `type: optional "third_party_interactive_content_enabled"`

          default: third_party_interactive_content_enabled

        - `current_value: optional boolean or null`

          Setting value immediately after this change

        - `previous_value: optional boolean or null`

          Setting value immediately before this change. Null means the setting had not been set for the organization, so its default applied.

      - `ClaudeMeetingsEnabled object`

        The Claude Meetings setting, which lets members add Claude to their meetings, was changed for the organization.

        - `type: optional "claude_meetings_enabled"`

          default: claude_meetings_enabled

        - `current_value: optional boolean or null`

          Setting value immediately after this change

        - `previous_value: optional boolean or null`

          Setting value immediately before this change. Null means the setting had not been set for the organization, so its default applied.

      - `ClaudeMeetingsExternalGuestsEnabled object`

        The setting that lets Claude join meetings that include people from outside the organization was changed for the organization.

        - `type: optional "claude_meetings_external_guests_enabled"`

          default: claude_meetings_external_guests_enabled

        - `current_value: optional boolean or null`

          Setting value immediately after this change

        - `previous_value: optional boolean or null`

          Setting value immediately before this change. Null means the setting had not been set for the organization, so its default applied.

      - `ClaudeMeetingsMemberConnectorsEnabled object`

        The setting that lets Claude use a member's connectors when that member asks during a meeting was changed for the organization.

        - `type: optional "claude_meetings_member_connectors_enabled"`

          default: claude_meetings_member_connectors_enabled

        - `current_value: optional boolean or null`

          Setting value immediately after this change

        - `previous_value: optional boolean or null`

          Setting value immediately before this change. Null means the setting had not been set for the organization, so its default applied.

      - `CodeExecutionEnabled object`

        The code execution setting, which lets Claude run code and create files, was changed for the organization.

        - `type: optional "code_execution_enabled"`

          default: code_execution_enabled

        - `current_value: optional boolean or null`

          Setting value immediately after this change

        - `previous_value: optional boolean or null`

          Setting value immediately before this change. Null means the setting had not been set for the organization.

      - `VoiceModeEnabled object`

        The setting that allows voice mode (spoken conversations with Claude) was changed for the organization.

        - `type: optional "voice_mode_enabled"`

          default: voice_mode_enabled

        - `current_value: optional boolean or null`

          Setting value immediately after this change

        - `previous_value: optional boolean or null`

          Setting value immediately before this change. Null means the setting had not been set for the organization, so its default applied.

      - `ClaudeMeetingsVoiceRequestsEnabled object`

        The setting that lets members ask Claude out loud, in meetings, for what needs their connectors was changed for the organization.

        - `type: optional "claude_meetings_voice_requests_enabled"`

          default: claude_meetings_voice_requests_enabled

        - `current_value: optional boolean or null`

          Setting value immediately after this change

        - `previous_value: optional boolean or null`

          Setting value immediately before this change. Null means the setting had not been set for the organization, so the plan default applied.

      - `ClaudeMeetingsTrustedGuestsEnabled object`

        The setting that allows trusted guests, people from outside the organization whom a member trusts, was changed.

        - `type: optional "claude_meetings_trusted_guests_enabled"`

          default: claude_meetings_trusted_guests_enabled

        - `current_value: optional boolean or null`

          Setting value immediately after this change

        - `previous_value: optional boolean or null`

          Setting value immediately before this change. Null means the setting had not been set for the organization, so the plan default applied.

      - `ClaudeMeetingsReplyLimitMembers object`

        The limit on how replies from members' connectors post, in meetings with only members and trusted guests, was changed.

        - `type: optional "claude_meetings_reply_limit_members"`

          default: claude_meetings_reply_limit_members

        - `current_value: optional "members_choose" or "never_post" or "require_review" or "unspecified" or null`

          Setting value immediately after this change

          - `"members_choose"`

          - `"never_post"`

          - `"require_review"`

          - `"unspecified"`

        - `previous_value: optional "members_choose" or "never_post" or "require_review" or "unspecified" or null`

          Setting value immediately before this change. Null means the setting had not been set for the organization, so members chose.

          - `"members_choose"`

          - `"never_post"`

          - `"require_review"`

          - `"unspecified"`

      - `ClaudeMeetingsReplyLimitGuests object`

        The limit on how replies from members' connectors post, in meetings with other external guests, was changed.

        - `type: optional "claude_meetings_reply_limit_guests"`

          default: claude_meetings_reply_limit_guests

        - `current_value: optional "members_choose" or "never_post" or "require_review" or "unspecified" or null`

          Setting value immediately after this change

          - `"members_choose"`

          - `"never_post"`

          - `"require_review"`

          - `"unspecified"`

        - `previous_value: optional "members_choose" or "never_post" or "require_review" or "unspecified" or null`

          Setting value immediately before this change. Null means the setting had not been set for the organization, so the default applied.

          - `"members_choose"`

          - `"never_post"`

          - `"require_review"`

          - `"unspecified"`

      - `ArtifactMotionRecordEnabled object`

        The setting that lets members record their screen, camera and microphone and add the recording to a Motion piece was changed for the organization.

        - `type: optional "artifact_motion_record_enabled"`

          default: artifact_motion_record_enabled

        - `current_value: optional boolean or null`

          Setting value immediately after this change

        - `previous_value: optional boolean or null`

          Setting value immediately before this change. Null means the setting had not been set for the organization, so the plan default applied.

      - `ClaudeMeetingsGuestCallLimit object`

        The most that Claude may do in meetings with other external guests was changed: answer, answer once a member approves it, or only transcribe.

        - `type: optional "claude_meetings_guest_call_limit"`

          default: claude_meetings_guest_call_limit

        - `current_value: optional "answers" or "asks_first" or "only_transcribes" or "unspecified" or null`

          Setting value immediately after this change

          - `"answers"`

          - `"asks_first"`

          - `"only_transcribes"`

          - `"unspecified"`

        - `previous_value: optional "answers" or "asks_first" or "only_transcribes" or "unspecified" or null`

          Setting value immediately before this change. Null means the setting had not been set for the organization, so the default applied.

          - `"answers"`

          - `"asks_first"`

          - `"only_transcribes"`

          - `"unspecified"`

      - `ClaudeMeetingsAutoJoinDefaultEnabled object`

        The setting for whether Auto-join in Claude Meetings is preselected and offered to members who have not chosen was changed for the organization.

        - `type: optional "claude_meetings_auto_join_default_enabled"`

          default: claude_meetings_auto_join_default_enabled

        - `current_value: optional boolean or null`

          Setting value immediately after this change

        - `previous_value: optional boolean or null`

          Setting value immediately before this change. Null means the setting had not been set for the organization, so it was on.

      - `ClaudeInXcodeEnabled object`

        The setting that lets members use Claude in Xcode was changed for the organization.

        - `type: optional "claude_in_xcode_enabled"`

          default: claude_in_xcode_enabled

        - `current_value: optional boolean or null`

          Setting value immediately after this change

        - `previous_value: optional boolean or null`

          Setting value immediately before this change. Null means the setting had not been set for the organization, so the default applied.

    - `id: optional string`

      Unique identifier for the activity e.g. 'activity_abcd1234'

    - `attestations: optional array of object`

      Legal attestations given with this change, such as "safe_for_phi"; empty when the request carried none.

      - `type: string`

        Attestation type, such as "safe_for_phi" (acceptance of the HIPAA notice shown for the change).

      - `content_hash: string`

        Digest of the legal text that was accepted, identifying its version, as the actor's client reported it (not verified against a known document).

    - `created_at: optional string`

      When this activity occurred.

      format: date-time

    - `organization_id: optional string or null`

      Organization ID this activity is associated with

    - `organization_uuid: optional string or null`

      Organization UUID where the activity occurred. Null when the activity is not tied to an organization (for example, login and logout events or calls to the Compliance API).

  - `OwnedProjectsAccessRestored object`

    Access to owned projects was restored.

    - `type: optional "owned_projects_access_restored"`

      default: owned_projects_access_restored

    - `actor: APIActor or UserActor or UnauthenticatedUserActor or 9 more`

      - `APIActor object`

        - `type: optional "api_actor"`

          default: api_actor

        - `api_key_id: string`

        - `ip_address: string`

        - `user_agent: string`

      - `UserActor object`

        - `type: optional "user_actor"`

          default: user_actor

        - `email_address: string`

          format: email

        - `ip_address: string`

        - `user_agent: string`

        - `user_id: string`

      - `UnauthenticatedUserActor object`

        - `type: optional "unauthenticated_user_actor"`

          default: unauthenticated_user_actor

        - `ip_address: string`

        - `user_agent: string`

        - `unauthenticated_email_address: optional string or null`

          format: email

      - `AnthropicActor object`

        - `type: optional "anthropic_actor"`

          default: anthropic_actor

        - `email_address: optional string or null`

          format: email

      - `SystemActor object`

        Automated background processing performed by Anthropic systems, acting
        without a user or customer credential.

        - `type: optional "system_actor"`

          default: system_actor

        - `service: optional string or null`

          Name of the automated process that performed the action, when known.

      - `AgentActor object`

        An agent acting under its own identity rather than a user's.

        - `type: optional "agent_actor"`

          default: agent_actor

        - `agent_id: string`

          The agent's ID, such as "cagt_01HX...".

      - `AdminAPIKeyActor object`

        - `type: optional "admin_api_key_actor"`

          default: admin_api_key_actor

        - `admin_api_key_id: string`

        - `ip_address: string`

        - `user_agent: string`

      - `ServiceAccountActor object`

        - `type: optional "service_account_actor"`

          default: service_account_actor

        - `ip_address: string`

        - `service_account_id: string`

        - `user_agent: string`

      - `ScimDirectorySyncActor object`

        - `type: optional "scim_directory_sync_actor"`

          default: scim_directory_sync_actor

        - `directory_id: string`

        - `workos_event_id: string`

        - `idp_connection_type: optional string or null`

      - `FederatedIdentityActor object`

        A federated external workload authenticated via a verified OIDC token.

        Carries the verified issuer, subject, and audience claims from the
        presented JWT.

        - `type: optional "federated_identity_actor"`

          default: federated_identity_actor

        - `issuer: string`

        - `subject: string`

        - `audience: optional array of string`

        - `ip_address: optional string or null`

        - `user_agent: optional string or null`

      - `FederatedActor object`

        An external identity asserted by a trusted provider — a cloud-provider
        gateway or a customer-registered federation issuer — acting without an
        Anthropic-provisioned account or service account.

        - `type: optional "federated_actor"`

          default: federated_actor

        - `provider: Aws or Azure or Gcp or Oidc`

          - `Aws object`

            Asserting party: the AWS account the organization is bound to.

            - `type: optional "aws"`

              default: aws

            - `account_id: string`

            - `signed_principal: string`

              The AWS-signed ARN of the IAM principal that requested the token.

          - `Azure object`

            Asserting party: the Azure subscription the organization is bound to.

            - `type: optional "azure"`

              default: azure

            - `subscription_id: string`

          - `Gcp object`

            Asserting party: the GCP project the organization is bound to.

            - `type: optional "gcp"`

              default: gcp

            - `project_number: string`

          - `Oidc object`

            Asserting party: a customer-registered OIDC federation issuer.

            - `type: optional "oidc"`

              default: oidc

            - `issuer: optional string or null`

              The federation issuer's URL. Null when the presented credential failed verification.

        - `ip_address: optional string or null`

        - `subject: optional string or null`

          The provider's verified identifier for the caller; its form depends on the provider.

        - `user_agent: optional string or null`

      - `AttestedDeviceActor object`

        An attested mobile device authenticated via Apple App Attest.

        - `type: optional "attested_device_actor"`

          default: attested_device_actor

        - `external_client_id: string`

        - `kid_hash: string`

        - `ip_address: optional string or null`

        - `user_agent: optional string or null`

    - `id: optional string`

      Unique identifier for the activity e.g. 'activity_abcd1234'

    - `created_at: optional string`

      When this activity occurred.

      format: date-time

    - `organization_id: optional string or null`

      Organization ID this activity is associated with

    - `organization_uuid: optional string or null`

      Organization UUID where the activity occurred. Null when the activity is not tied to an organization (for example, login and logout events or calls to the Compliance API).

    - `user_id: optional string or null`

      Tagged ID of the member whose access to their owned projects was restored, when known.

  - `ParentOrganizationCentralizedManagementEnrolled object`

    A parent organization was enrolled in centralized management.

    - `type: optional "parent_organization_centralized_management_enrolled"`

      default: parent_organization_centralized_management_enrolled

    - `actor: APIActor or UserActor or UnauthenticatedUserActor or 9 more`

      - `APIActor object`

        - `type: optional "api_actor"`

          default: api_actor

        - `api_key_id: string`

        - `ip_address: string`

        - `user_agent: string`

      - `UserActor object`

        - `type: optional "user_actor"`

          default: user_actor

        - `email_address: string`

          format: email

        - `ip_address: string`

        - `user_agent: string`

        - `user_id: string`

      - `UnauthenticatedUserActor object`

        - `type: optional "unauthenticated_user_actor"`

          default: unauthenticated_user_actor

        - `ip_address: string`

        - `user_agent: string`

        - `unauthenticated_email_address: optional string or null`

          format: email

      - `AnthropicActor object`

        - `type: optional "anthropic_actor"`

          default: anthropic_actor

        - `email_address: optional string or null`

          format: email

      - `SystemActor object`

        Automated background processing performed by Anthropic systems, acting
        without a user or customer credential.

        - `type: optional "system_actor"`

          default: system_actor

        - `service: optional string or null`

          Name of the automated process that performed the action, when known.

      - `AgentActor object`

        An agent acting under its own identity rather than a user's.

        - `type: optional "agent_actor"`

          default: agent_actor

        - `agent_id: string`

          The agent's ID, such as "cagt_01HX...".

      - `AdminAPIKeyActor object`

        - `type: optional "admin_api_key_actor"`

          default: admin_api_key_actor

        - `admin_api_key_id: string`

        - `ip_address: string`

        - `user_agent: string`

      - `ServiceAccountActor object`

        - `type: optional "service_account_actor"`

          default: service_account_actor

        - `ip_address: string`

        - `service_account_id: string`

        - `user_agent: string`

      - `ScimDirectorySyncActor object`

        - `type: optional "scim_directory_sync_actor"`

          default: scim_directory_sync_actor

        - `directory_id: string`

        - `workos_event_id: string`

        - `idp_connection_type: optional string or null`

      - `FederatedIdentityActor object`

        A federated external workload authenticated via a verified OIDC token.

        Carries the verified issuer, subject, and audience claims from the
        presented JWT.

        - `type: optional "federated_identity_actor"`

          default: federated_identity_actor

        - `issuer: string`

        - `subject: string`

        - `audience: optional array of string`

        - `ip_address: optional string or null`

        - `user_agent: optional string or null`

      - `FederatedActor object`

        An external identity asserted by a trusted provider — a cloud-provider
        gateway or a customer-registered federation issuer — acting without an
        Anthropic-provisioned account or service account.

        - `type: optional "federated_actor"`

          default: federated_actor

        - `provider: Aws or Azure or Gcp or Oidc`

          - `Aws object`

            Asserting party: the AWS account the organization is bound to.

            - `type: optional "aws"`

              default: aws

            - `account_id: string`

            - `signed_principal: string`

              The AWS-signed ARN of the IAM principal that requested the token.

          - `Azure object`

            Asserting party: the Azure subscription the organization is bound to.

            - `type: optional "azure"`

              default: azure

            - `subscription_id: string`

          - `Gcp object`

            Asserting party: the GCP project the organization is bound to.

            - `type: optional "gcp"`

              default: gcp

            - `project_number: string`

          - `Oidc object`

            Asserting party: a customer-registered OIDC federation issuer.

            - `type: optional "oidc"`

              default: oidc

            - `issuer: optional string or null`

              The federation issuer's URL. Null when the presented credential failed verification.

        - `ip_address: optional string or null`

        - `subject: optional string or null`

          The provider's verified identifier for the caller; its form depends on the provider.

        - `user_agent: optional string or null`

      - `AttestedDeviceActor object`

        An attested mobile device authenticated via Apple App Attest.

        - `type: optional "attested_device_actor"`

          default: attested_device_actor

        - `external_client_id: string`

        - `kid_hash: string`

        - `ip_address: optional string or null`

        - `user_agent: optional string or null`

    - `parent_organization_id: string`

      The parent organization that was enrolled in centralized management.

    - `id: optional string`

      Unique identifier for the activity e.g. 'activity_abcd1234'

    - `created_at: optional string`

      When this activity occurred.

      format: date-time

    - `members: optional array of object`

      The members granted parent-organization roles at enrollment.

      - `role: "admin" or "owner" or "unspecified"`

        The parent-organization role held.

        - `"admin"`

        - `"owner"`

        - `"unspecified"`

      - `user_id: string`

        Tagged ID of the member's account.

    - `organization_id: optional string or null`

      Organization ID this activity is associated with

    - `organization_uuid: optional string or null`

      Organization UUID where the activity occurred. Null when the activity is not tied to an organization (for example, login and logout events or calls to the Compliance API).

  - `ParentOrganizationCentralizedManagementOrganizationUpdated object`

    An organization's approval of its parent organization's Centralized Management setup changed, or its administrators were reminded to approve.

    - `type: optional "parent_organization_centralized_management_organization_updated"`

      default: parent_organization_centralized_management_organization_updated

    - `action: "approval_withdrawn" or "approved" or "force_included" or 3 more`

      How the organization's approval changed.

      - `"approval_withdrawn"`

      - `"approved"`

      - `"force_included"`

      - `"joined"`

      - `"reminder_sent"`

      - `"unspecified"`

    - `actor: APIActor or UserActor or UnauthenticatedUserActor or 9 more`

      - `APIActor object`

        - `type: optional "api_actor"`

          default: api_actor

        - `api_key_id: string`

        - `ip_address: string`

        - `user_agent: string`

      - `UserActor object`

        - `type: optional "user_actor"`

          default: user_actor

        - `email_address: string`

          format: email

        - `ip_address: string`

        - `user_agent: string`

        - `user_id: string`

      - `UnauthenticatedUserActor object`

        - `type: optional "unauthenticated_user_actor"`

          default: unauthenticated_user_actor

        - `ip_address: string`

        - `user_agent: string`

        - `unauthenticated_email_address: optional string or null`

          format: email

      - `AnthropicActor object`

        - `type: optional "anthropic_actor"`

          default: anthropic_actor

        - `email_address: optional string or null`

          format: email

      - `SystemActor object`

        Automated background processing performed by Anthropic systems, acting
        without a user or customer credential.

        - `type: optional "system_actor"`

          default: system_actor

        - `service: optional string or null`

          Name of the automated process that performed the action, when known.

      - `AgentActor object`

        An agent acting under its own identity rather than a user's.

        - `type: optional "agent_actor"`

          default: agent_actor

        - `agent_id: string`

          The agent's ID, such as "cagt_01HX...".

      - `AdminAPIKeyActor object`

        - `type: optional "admin_api_key_actor"`

          default: admin_api_key_actor

        - `admin_api_key_id: string`

        - `ip_address: string`

        - `user_agent: string`

      - `ServiceAccountActor object`

        - `type: optional "service_account_actor"`

          default: service_account_actor

        - `ip_address: string`

        - `service_account_id: string`

        - `user_agent: string`

      - `ScimDirectorySyncActor object`

        - `type: optional "scim_directory_sync_actor"`

          default: scim_directory_sync_actor

        - `directory_id: string`

        - `workos_event_id: string`

        - `idp_connection_type: optional string or null`

      - `FederatedIdentityActor object`

        A federated external workload authenticated via a verified OIDC token.

        Carries the verified issuer, subject, and audience claims from the
        presented JWT.

        - `type: optional "federated_identity_actor"`

          default: federated_identity_actor

        - `issuer: string`

        - `subject: string`

        - `audience: optional array of string`

        - `ip_address: optional string or null`

        - `user_agent: optional string or null`

      - `FederatedActor object`

        An external identity asserted by a trusted provider — a cloud-provider
        gateway or a customer-registered federation issuer — acting without an
        Anthropic-provisioned account or service account.

        - `type: optional "federated_actor"`

          default: federated_actor

        - `provider: Aws or Azure or Gcp or Oidc`

          - `Aws object`

            Asserting party: the AWS account the organization is bound to.

            - `type: optional "aws"`

              default: aws

            - `account_id: string`

            - `signed_principal: string`

              The AWS-signed ARN of the IAM principal that requested the token.

          - `Azure object`

            Asserting party: the Azure subscription the organization is bound to.

            - `type: optional "azure"`

              default: azure

            - `subscription_id: string`

          - `Gcp object`

            Asserting party: the GCP project the organization is bound to.

            - `type: optional "gcp"`

              default: gcp

            - `project_number: string`

          - `Oidc object`

            Asserting party: a customer-registered OIDC federation issuer.

            - `type: optional "oidc"`

              default: oidc

            - `issuer: optional string or null`

              The federation issuer's URL. Null when the presented credential failed verification.

        - `ip_address: optional string or null`

        - `subject: optional string or null`

          The provider's verified identifier for the caller; its form depends on the provider.

        - `user_agent: optional string or null`

      - `AttestedDeviceActor object`

        An attested mobile device authenticated via Apple App Attest.

        - `type: optional "attested_device_actor"`

          default: attested_device_actor

        - `external_client_id: string`

        - `kid_hash: string`

        - `ip_address: optional string or null`

        - `user_agent: optional string or null`

    - `parent_organization_id: string`

      The parent organization running the setup, e.g. "parent_org_01HX...".

    - `id: optional string`

      Unique identifier for the activity e.g. 'activity_abcd1234'

    - `created_at: optional string`

      When this activity occurred.

      format: date-time

    - `organization_id: optional string or null`

      Organization ID this activity is associated with

    - `organization_uuid: optional string or null`

      Organization UUID where the activity occurred. Null when the activity is not tied to an organization (for example, login and logout events or calls to the Compliance API).

    - `set_changed_at: optional string or null`

      The version of the proposed administrators the approval, withdrawal or inclusion applied to (absent for reminders).

      format: date-time

    - `target_organization_uuid: optional string or null`

      The UUID of the organization whose approval changed. Not set on events recorded before this field existed.

    - `target_organization_id: string`

      **Deprecated**

      The organization whose approval changed, e.g. "org_01HX...". Deprecated: use target_organization_uuid instead.

  - `ParentOrganizationCentralizedManagementSetupUpdated object`

    The Centralized Management setup of a parent organization changed: it was started or abandoned, its proposed administrators changed, its remaining organizations were force approved, or it completed.

    - `type: optional "parent_organization_centralized_management_setup_updated"`

      default: parent_organization_centralized_management_setup_updated

    - `action: "abandoned" or "child_joined" or "completed" or 7 more`

      How the setup changed.

      - `"abandoned"`

      - `"child_joined"`

      - `"completed"`

      - `"force_approved"`

      - `"nominee_added"`

      - `"nominee_removed"`

      - `"nominee_role_changed"`

      - `"restarted"`

      - `"started"`

      - `"unspecified"`

    - `actor: APIActor or UserActor or UnauthenticatedUserActor or 9 more`

      - `APIActor object`

        - `type: optional "api_actor"`

          default: api_actor

        - `api_key_id: string`

        - `ip_address: string`

        - `user_agent: string`

      - `UserActor object`

        - `type: optional "user_actor"`

          default: user_actor

        - `email_address: string`

          format: email

        - `ip_address: string`

        - `user_agent: string`

        - `user_id: string`

      - `UnauthenticatedUserActor object`

        - `type: optional "unauthenticated_user_actor"`

          default: unauthenticated_user_actor

        - `ip_address: string`

        - `user_agent: string`

        - `unauthenticated_email_address: optional string or null`

          format: email

      - `AnthropicActor object`

        - `type: optional "anthropic_actor"`

          default: anthropic_actor

        - `email_address: optional string or null`

          format: email

      - `SystemActor object`

        Automated background processing performed by Anthropic systems, acting
        without a user or customer credential.

        - `type: optional "system_actor"`

          default: system_actor

        - `service: optional string or null`

          Name of the automated process that performed the action, when known.

      - `AgentActor object`

        An agent acting under its own identity rather than a user's.

        - `type: optional "agent_actor"`

          default: agent_actor

        - `agent_id: string`

          The agent's ID, such as "cagt_01HX...".

      - `AdminAPIKeyActor object`

        - `type: optional "admin_api_key_actor"`

          default: admin_api_key_actor

        - `admin_api_key_id: string`

        - `ip_address: string`

        - `user_agent: string`

      - `ServiceAccountActor object`

        - `type: optional "service_account_actor"`

          default: service_account_actor

        - `ip_address: string`

        - `service_account_id: string`

        - `user_agent: string`

      - `ScimDirectorySyncActor object`

        - `type: optional "scim_directory_sync_actor"`

          default: scim_directory_sync_actor

        - `directory_id: string`

        - `workos_event_id: string`

        - `idp_connection_type: optional string or null`

      - `FederatedIdentityActor object`

        A federated external workload authenticated via a verified OIDC token.

        Carries the verified issuer, subject, and audience claims from the
        presented JWT.

        - `type: optional "federated_identity_actor"`

          default: federated_identity_actor

        - `issuer: string`

        - `subject: string`

        - `audience: optional array of string`

        - `ip_address: optional string or null`

        - `user_agent: optional string or null`

      - `FederatedActor object`

        An external identity asserted by a trusted provider — a cloud-provider
        gateway or a customer-registered federation issuer — acting without an
        Anthropic-provisioned account or service account.

        - `type: optional "federated_actor"`

          default: federated_actor

        - `provider: Aws or Azure or Gcp or Oidc`

          - `Aws object`

            Asserting party: the AWS account the organization is bound to.

            - `type: optional "aws"`

              default: aws

            - `account_id: string`

            - `signed_principal: string`

              The AWS-signed ARN of the IAM principal that requested the token.

          - `Azure object`

            Asserting party: the Azure subscription the organization is bound to.

            - `type: optional "azure"`

              default: azure

            - `subscription_id: string`

          - `Gcp object`

            Asserting party: the GCP project the organization is bound to.

            - `type: optional "gcp"`

              default: gcp

            - `project_number: string`

          - `Oidc object`

            Asserting party: a customer-registered OIDC federation issuer.

            - `type: optional "oidc"`

              default: oidc

            - `issuer: optional string or null`

              The federation issuer's URL. Null when the presented credential failed verification.

        - `ip_address: optional string or null`

        - `subject: optional string or null`

          The provider's verified identifier for the caller; its form depends on the provider.

        - `user_agent: optional string or null`

      - `AttestedDeviceActor object`

        An attested mobile device authenticated via Apple App Attest.

        - `type: optional "attested_device_actor"`

          default: attested_device_actor

        - `external_client_id: string`

        - `kid_hash: string`

        - `ip_address: optional string or null`

        - `user_agent: optional string or null`

    - `parent_organization_id: string`

      The parent organization whose setup changed, e.g. "parent_org_01HX...".

    - `id: optional string`

      Unique identifier for the activity e.g. 'activity_abcd1234'

    - `created_at: optional string`

      When this activity occurred.

      format: date-time

    - `nominated_via_organization_uuid: optional string or null`

      The UUID of the organization the administrator was proposed through (nominee_added). Not set on events recorded before this field existed.

    - `nominee_account_id: optional string or null`

      The administrator added to or removed from the proposed administrators, or whose role changed (nominee_added, nominee_removed, nominee_role_changed), e.g. "user_01HX...".

    - `nominee_role: optional "admin" or "owner" or "unspecified" or null`

      The role the administrator is proposed for (nominee_added, nominee_role_changed).

      - `"admin"`

      - `"owner"`

      - `"unspecified"`

    - `organization_id: optional string or null`

      Organization ID this activity is associated with

    - `organization_uuid: optional string or null`

      Organization UUID where the activity occurred. Null when the activity is not tied to an organization (for example, login and logout events or calls to the Compliance API).

    - `set_changed_at: optional string or null`

      When the proposed administrators last changed as of this event; events sharing this value belong to the same version of the proposed administrators.

      format: date-time

    - `nominated_via_organization_id: optional string or null`

      **Deprecated**

      The organization the administrator was proposed through (nominee_added), e.g. "org_01HX...". Deprecated: use nominated_via_organization_uuid instead.

  - `ParentOrganizationCentralizedManagementUnenrolled object`

    A parent organization was unenrolled from centralized management.

    - `type: optional "parent_organization_centralized_management_unenrolled"`

      default: parent_organization_centralized_management_unenrolled

    - `actor: APIActor or UserActor or UnauthenticatedUserActor or 9 more`

      - `APIActor object`

        - `type: optional "api_actor"`

          default: api_actor

        - `api_key_id: string`

        - `ip_address: string`

        - `user_agent: string`

      - `UserActor object`

        - `type: optional "user_actor"`

          default: user_actor

        - `email_address: string`

          format: email

        - `ip_address: string`

        - `user_agent: string`

        - `user_id: string`

      - `UnauthenticatedUserActor object`

        - `type: optional "unauthenticated_user_actor"`

          default: unauthenticated_user_actor

        - `ip_address: string`

        - `user_agent: string`

        - `unauthenticated_email_address: optional string or null`

          format: email

      - `AnthropicActor object`

        - `type: optional "anthropic_actor"`

          default: anthropic_actor

        - `email_address: optional string or null`

          format: email

      - `SystemActor object`

        Automated background processing performed by Anthropic systems, acting
        without a user or customer credential.

        - `type: optional "system_actor"`

          default: system_actor

        - `service: optional string or null`

          Name of the automated process that performed the action, when known.

      - `AgentActor object`

        An agent acting under its own identity rather than a user's.

        - `type: optional "agent_actor"`

          default: agent_actor

        - `agent_id: string`

          The agent's ID, such as "cagt_01HX...".

      - `AdminAPIKeyActor object`

        - `type: optional "admin_api_key_actor"`

          default: admin_api_key_actor

        - `admin_api_key_id: string`

        - `ip_address: string`

        - `user_agent: string`

      - `ServiceAccountActor object`

        - `type: optional "service_account_actor"`

          default: service_account_actor

        - `ip_address: string`

        - `service_account_id: string`

        - `user_agent: string`

      - `ScimDirectorySyncActor object`

        - `type: optional "scim_directory_sync_actor"`

          default: scim_directory_sync_actor

        - `directory_id: string`

        - `workos_event_id: string`

        - `idp_connection_type: optional string or null`

      - `FederatedIdentityActor object`

        A federated external workload authenticated via a verified OIDC token.

        Carries the verified issuer, subject, and audience claims from the
        presented JWT.

        - `type: optional "federated_identity_actor"`

          default: federated_identity_actor

        - `issuer: string`

        - `subject: string`

        - `audience: optional array of string`

        - `ip_address: optional string or null`

        - `user_agent: optional string or null`

      - `FederatedActor object`

        An external identity asserted by a trusted provider — a cloud-provider
        gateway or a customer-registered federation issuer — acting without an
        Anthropic-provisioned account or service account.

        - `type: optional "federated_actor"`

          default: federated_actor

        - `provider: Aws or Azure or Gcp or Oidc`

          - `Aws object`

            Asserting party: the AWS account the organization is bound to.

            - `type: optional "aws"`

              default: aws

            - `account_id: string`

            - `signed_principal: string`

              The AWS-signed ARN of the IAM principal that requested the token.

          - `Azure object`

            Asserting party: the Azure subscription the organization is bound to.

            - `type: optional "azure"`

              default: azure

            - `subscription_id: string`

          - `Gcp object`

            Asserting party: the GCP project the organization is bound to.

            - `type: optional "gcp"`

              default: gcp

            - `project_number: string`

          - `Oidc object`

            Asserting party: a customer-registered OIDC federation issuer.

            - `type: optional "oidc"`

              default: oidc

            - `issuer: optional string or null`

              The federation issuer's URL. Null when the presented credential failed verification.

        - `ip_address: optional string or null`

        - `subject: optional string or null`

          The provider's verified identifier for the caller; its form depends on the provider.

        - `user_agent: optional string or null`

      - `AttestedDeviceActor object`

        An attested mobile device authenticated via Apple App Attest.

        - `type: optional "attested_device_actor"`

          default: attested_device_actor

        - `external_client_id: string`

        - `kid_hash: string`

        - `ip_address: optional string or null`

        - `user_agent: optional string or null`

    - `parent_organization_id: string`

      The parent organization that was unenrolled from centralized management.

    - `id: optional string`

      Unique identifier for the activity e.g. 'activity_abcd1234'

    - `created_at: optional string`

      When this activity occurred.

      format: date-time

    - `members: optional array of object`

      The members whose parent-organization roles were revoked at unenrollment.

      - `role: "admin" or "owner" or "unspecified"`

        The parent-organization role held.

        - `"admin"`

        - `"owner"`

        - `"unspecified"`

      - `user_id: string`

        Tagged ID of the member's account.

    - `organization_id: optional string or null`

      Organization ID this activity is associated with

    - `organization_uuid: optional string or null`

      Organization UUID where the activity occurred. Null when the activity is not tied to an organization (for example, login and logout events or calls to the Compliance API).

  - `ParentOrganizationChildAttached object`

    An organization was attached to a parent organization.

    - `type: optional "parent_organization_child_attached"`

      default: parent_organization_child_attached

    - `actor: APIActor or UserActor or UnauthenticatedUserActor or 9 more`

      - `APIActor object`

        - `type: optional "api_actor"`

          default: api_actor

        - `api_key_id: string`

        - `ip_address: string`

        - `user_agent: string`

      - `UserActor object`

        - `type: optional "user_actor"`

          default: user_actor

        - `email_address: string`

          format: email

        - `ip_address: string`

        - `user_agent: string`

        - `user_id: string`

      - `UnauthenticatedUserActor object`

        - `type: optional "unauthenticated_user_actor"`

          default: unauthenticated_user_actor

        - `ip_address: string`

        - `user_agent: string`

        - `unauthenticated_email_address: optional string or null`

          format: email

      - `AnthropicActor object`

        - `type: optional "anthropic_actor"`

          default: anthropic_actor

        - `email_address: optional string or null`

          format: email

      - `SystemActor object`

        Automated background processing performed by Anthropic systems, acting
        without a user or customer credential.

        - `type: optional "system_actor"`

          default: system_actor

        - `service: optional string or null`

          Name of the automated process that performed the action, when known.

      - `AgentActor object`

        An agent acting under its own identity rather than a user's.

        - `type: optional "agent_actor"`

          default: agent_actor

        - `agent_id: string`

          The agent's ID, such as "cagt_01HX...".

      - `AdminAPIKeyActor object`

        - `type: optional "admin_api_key_actor"`

          default: admin_api_key_actor

        - `admin_api_key_id: string`

        - `ip_address: string`

        - `user_agent: string`

      - `ServiceAccountActor object`

        - `type: optional "service_account_actor"`

          default: service_account_actor

        - `ip_address: string`

        - `service_account_id: string`

        - `user_agent: string`

      - `ScimDirectorySyncActor object`

        - `type: optional "scim_directory_sync_actor"`

          default: scim_directory_sync_actor

        - `directory_id: string`

        - `workos_event_id: string`

        - `idp_connection_type: optional string or null`

      - `FederatedIdentityActor object`

        A federated external workload authenticated via a verified OIDC token.

        Carries the verified issuer, subject, and audience claims from the
        presented JWT.

        - `type: optional "federated_identity_actor"`

          default: federated_identity_actor

        - `issuer: string`

        - `subject: string`

        - `audience: optional array of string`

        - `ip_address: optional string or null`

        - `user_agent: optional string or null`

      - `FederatedActor object`

        An external identity asserted by a trusted provider — a cloud-provider
        gateway or a customer-registered federation issuer — acting without an
        Anthropic-provisioned account or service account.

        - `type: optional "federated_actor"`

          default: federated_actor

        - `provider: Aws or Azure or Gcp or Oidc`

          - `Aws object`

            Asserting party: the AWS account the organization is bound to.

            - `type: optional "aws"`

              default: aws

            - `account_id: string`

            - `signed_principal: string`

              The AWS-signed ARN of the IAM principal that requested the token.

          - `Azure object`

            Asserting party: the Azure subscription the organization is bound to.

            - `type: optional "azure"`

              default: azure

            - `subscription_id: string`

          - `Gcp object`

            Asserting party: the GCP project the organization is bound to.

            - `type: optional "gcp"`

              default: gcp

            - `project_number: string`

          - `Oidc object`

            Asserting party: a customer-registered OIDC federation issuer.

            - `type: optional "oidc"`

              default: oidc

            - `issuer: optional string or null`

              The federation issuer's URL. Null when the presented credential failed verification.

        - `ip_address: optional string or null`

        - `subject: optional string or null`

          The provider's verified identifier for the caller; its form depends on the provider.

        - `user_agent: optional string or null`

      - `AttestedDeviceActor object`

        An attested mobile device authenticated via Apple App Attest.

        - `type: optional "attested_device_actor"`

          default: attested_device_actor

        - `external_client_id: string`

        - `kid_hash: string`

        - `ip_address: optional string or null`

        - `user_agent: optional string or null`

    - `attached_organization_uuid: string`

      The UUID of the organization that was attached.

    - `parent_organization_id: string`

      The parent organization that the organization joined, e.g. "parent_org_01HX...".

    - `id: optional string`

      Unique identifier for the activity e.g. 'activity_abcd1234'

    - `created_at: optional string`

      When this activity occurred.

      format: date-time

    - `organization_id: optional string or null`

      Organization ID this activity is associated with

    - `organization_uuid: optional string or null`

      Organization UUID where the activity occurred. Null when the activity is not tied to an organization (for example, login and logout events or calls to the Compliance API).

  - `ParentOrganizationChildDetached object`

    An organization was detached from its parent organization.

    - `type: optional "parent_organization_child_detached"`

      default: parent_organization_child_detached

    - `actor: APIActor or UserActor or UnauthenticatedUserActor or 9 more`

      - `APIActor object`

        - `type: optional "api_actor"`

          default: api_actor

        - `api_key_id: string`

        - `ip_address: string`

        - `user_agent: string`

      - `UserActor object`

        - `type: optional "user_actor"`

          default: user_actor

        - `email_address: string`

          format: email

        - `ip_address: string`

        - `user_agent: string`

        - `user_id: string`

      - `UnauthenticatedUserActor object`

        - `type: optional "unauthenticated_user_actor"`

          default: unauthenticated_user_actor

        - `ip_address: string`

        - `user_agent: string`

        - `unauthenticated_email_address: optional string or null`

          format: email

      - `AnthropicActor object`

        - `type: optional "anthropic_actor"`

          default: anthropic_actor

        - `email_address: optional string or null`

          format: email

      - `SystemActor object`

        Automated background processing performed by Anthropic systems, acting
        without a user or customer credential.

        - `type: optional "system_actor"`

          default: system_actor

        - `service: optional string or null`

          Name of the automated process that performed the action, when known.

      - `AgentActor object`

        An agent acting under its own identity rather than a user's.

        - `type: optional "agent_actor"`

          default: agent_actor

        - `agent_id: string`

          The agent's ID, such as "cagt_01HX...".

      - `AdminAPIKeyActor object`

        - `type: optional "admin_api_key_actor"`

          default: admin_api_key_actor

        - `admin_api_key_id: string`

        - `ip_address: string`

        - `user_agent: string`

      - `ServiceAccountActor object`

        - `type: optional "service_account_actor"`

          default: service_account_actor

        - `ip_address: string`

        - `service_account_id: string`

        - `user_agent: string`

      - `ScimDirectorySyncActor object`

        - `type: optional "scim_directory_sync_actor"`

          default: scim_directory_sync_actor

        - `directory_id: string`

        - `workos_event_id: string`

        - `idp_connection_type: optional string or null`

      - `FederatedIdentityActor object`

        A federated external workload authenticated via a verified OIDC token.

        Carries the verified issuer, subject, and audience claims from the
        presented JWT.

        - `type: optional "federated_identity_actor"`

          default: federated_identity_actor

        - `issuer: string`

        - `subject: string`

        - `audience: optional array of string`

        - `ip_address: optional string or null`

        - `user_agent: optional string or null`

      - `FederatedActor object`

        An external identity asserted by a trusted provider — a cloud-provider
        gateway or a customer-registered federation issuer — acting without an
        Anthropic-provisioned account or service account.

        - `type: optional "federated_actor"`

          default: federated_actor

        - `provider: Aws or Azure or Gcp or Oidc`

          - `Aws object`

            Asserting party: the AWS account the organization is bound to.

            - `type: optional "aws"`

              default: aws

            - `account_id: string`

            - `signed_principal: string`

              The AWS-signed ARN of the IAM principal that requested the token.

          - `Azure object`

            Asserting party: the Azure subscription the organization is bound to.

            - `type: optional "azure"`

              default: azure

            - `subscription_id: string`

          - `Gcp object`

            Asserting party: the GCP project the organization is bound to.

            - `type: optional "gcp"`

              default: gcp

            - `project_number: string`

          - `Oidc object`

            Asserting party: a customer-registered OIDC federation issuer.

            - `type: optional "oidc"`

              default: oidc

            - `issuer: optional string or null`

              The federation issuer's URL. Null when the presented credential failed verification.

        - `ip_address: optional string or null`

        - `subject: optional string or null`

          The provider's verified identifier for the caller; its form depends on the provider.

        - `user_agent: optional string or null`

      - `AttestedDeviceActor object`

        An attested mobile device authenticated via Apple App Attest.

        - `type: optional "attested_device_actor"`

          default: attested_device_actor

        - `external_client_id: string`

        - `kid_hash: string`

        - `ip_address: optional string or null`

        - `user_agent: optional string or null`

    - `parent_organization_id: string`

      The parent organization that the organization left, e.g. "parent_org_01HX...".

    - `id: optional string`

      Unique identifier for the activity e.g. 'activity_abcd1234'

    - `created_at: optional string`

      When this activity occurred.

      format: date-time

    - `detached_organization_uuid: optional string or null`

      The UUID of the organization that was detached. Not set on events recorded before this field existed.

    - `organization_id: optional string or null`

      Organization ID this activity is associated with

    - `organization_uuid: optional string or null`

      Organization UUID where the activity occurred. Null when the activity is not tied to an organization (for example, login and logout events or calls to the Compliance API).

    - `detached_organization_id: string`

      **Deprecated**

      The organization that was detached, e.g. "org_01HX...". Deprecated: use detached_organization_uuid instead.

  - `ParentOrganizationMemberRemoved object`

    A parent-organization admin role was removed from a user.

    - `type: optional "parent_organization_member_removed"`

      default: parent_organization_member_removed

    - `actor: APIActor or UserActor or UnauthenticatedUserActor or 9 more`

      - `APIActor object`

        - `type: optional "api_actor"`

          default: api_actor

        - `api_key_id: string`

        - `ip_address: string`

        - `user_agent: string`

      - `UserActor object`

        - `type: optional "user_actor"`

          default: user_actor

        - `email_address: string`

          format: email

        - `ip_address: string`

        - `user_agent: string`

        - `user_id: string`

      - `UnauthenticatedUserActor object`

        - `type: optional "unauthenticated_user_actor"`

          default: unauthenticated_user_actor

        - `ip_address: string`

        - `user_agent: string`

        - `unauthenticated_email_address: optional string or null`

          format: email

      - `AnthropicActor object`

        - `type: optional "anthropic_actor"`

          default: anthropic_actor

        - `email_address: optional string or null`

          format: email

      - `SystemActor object`

        Automated background processing performed by Anthropic systems, acting
        without a user or customer credential.

        - `type: optional "system_actor"`

          default: system_actor

        - `service: optional string or null`

          Name of the automated process that performed the action, when known.

      - `AgentActor object`

        An agent acting under its own identity rather than a user's.

        - `type: optional "agent_actor"`

          default: agent_actor

        - `agent_id: string`

          The agent's ID, such as "cagt_01HX...".

      - `AdminAPIKeyActor object`

        - `type: optional "admin_api_key_actor"`

          default: admin_api_key_actor

        - `admin_api_key_id: string`

        - `ip_address: string`

        - `user_agent: string`

      - `ServiceAccountActor object`

        - `type: optional "service_account_actor"`

          default: service_account_actor

        - `ip_address: string`

        - `service_account_id: string`

        - `user_agent: string`

      - `ScimDirectorySyncActor object`

        - `type: optional "scim_directory_sync_actor"`

          default: scim_directory_sync_actor

        - `directory_id: string`

        - `workos_event_id: string`

        - `idp_connection_type: optional string or null`

      - `FederatedIdentityActor object`

        A federated external workload authenticated via a verified OIDC token.

        Carries the verified issuer, subject, and audience claims from the
        presented JWT.

        - `type: optional "federated_identity_actor"`

          default: federated_identity_actor

        - `issuer: string`

        - `subject: string`

        - `audience: optional array of string`

        - `ip_address: optional string or null`

        - `user_agent: optional string or null`

      - `FederatedActor object`

        An external identity asserted by a trusted provider — a cloud-provider
        gateway or a customer-registered federation issuer — acting without an
        Anthropic-provisioned account or service account.

        - `type: optional "federated_actor"`

          default: federated_actor

        - `provider: Aws or Azure or Gcp or Oidc`

          - `Aws object`

            Asserting party: the AWS account the organization is bound to.

            - `type: optional "aws"`

              default: aws

            - `account_id: string`

            - `signed_principal: string`

              The AWS-signed ARN of the IAM principal that requested the token.

          - `Azure object`

            Asserting party: the Azure subscription the organization is bound to.

            - `type: optional "azure"`

              default: azure

            - `subscription_id: string`

          - `Gcp object`

            Asserting party: the GCP project the organization is bound to.

            - `type: optional "gcp"`

              default: gcp

            - `project_number: string`

          - `Oidc object`

            Asserting party: a customer-registered OIDC federation issuer.

            - `type: optional "oidc"`

              default: oidc

            - `issuer: optional string or null`

              The federation issuer's URL. Null when the presented credential failed verification.

        - `ip_address: optional string or null`

        - `subject: optional string or null`

          The provider's verified identifier for the caller; its form depends on the provider.

        - `user_agent: optional string or null`

      - `AttestedDeviceActor object`

        An attested mobile device authenticated via Apple App Attest.

        - `type: optional "attested_device_actor"`

          default: attested_device_actor

        - `external_client_id: string`

        - `kid_hash: string`

        - `ip_address: optional string or null`

        - `user_agent: optional string or null`

    - `parent_organization_id: string`

      The parent organization whose admin roster was changed.

    - `role: string`

      The role the user held on the parent organization at the time of removal.

    - `user_id: string`

      The user whose parent-organization admin role was removed.

    - `id: optional string`

      Unique identifier for the activity e.g. 'activity_abcd1234'

    - `created_at: optional string`

      When this activity occurred.

      format: date-time

    - `organization_id: optional string or null`

      Organization ID this activity is associated with

    - `organization_uuid: optional string or null`

      Organization UUID where the activity occurred. Null when the activity is not tied to an organization (for example, login and logout events or calls to the Compliance API).

  - `ParentOrganizationMemberUpdated object`

    A parent-organization admin role was granted or changed for a user.

    - `type: optional "parent_organization_member_updated"`

      default: parent_organization_member_updated

    - `action: "added" or "role_changed" or "unspecified"`

      Whether the user was newly granted the role or had an existing role changed.

      - `"added"`

      - `"role_changed"`

      - `"unspecified"`

    - `actor: APIActor or UserActor or UnauthenticatedUserActor or 9 more`

      - `APIActor object`

        - `type: optional "api_actor"`

          default: api_actor

        - `api_key_id: string`

        - `ip_address: string`

        - `user_agent: string`

      - `UserActor object`

        - `type: optional "user_actor"`

          default: user_actor

        - `email_address: string`

          format: email

        - `ip_address: string`

        - `user_agent: string`

        - `user_id: string`

      - `UnauthenticatedUserActor object`

        - `type: optional "unauthenticated_user_actor"`

          default: unauthenticated_user_actor

        - `ip_address: string`

        - `user_agent: string`

        - `unauthenticated_email_address: optional string or null`

          format: email

      - `AnthropicActor object`

        - `type: optional "anthropic_actor"`

          default: anthropic_actor

        - `email_address: optional string or null`

          format: email

      - `SystemActor object`

        Automated background processing performed by Anthropic systems, acting
        without a user or customer credential.

        - `type: optional "system_actor"`

          default: system_actor

        - `service: optional string or null`

          Name of the automated process that performed the action, when known.

      - `AgentActor object`

        An agent acting under its own identity rather than a user's.

        - `type: optional "agent_actor"`

          default: agent_actor

        - `agent_id: string`

          The agent's ID, such as "cagt_01HX...".

      - `AdminAPIKeyActor object`

        - `type: optional "admin_api_key_actor"`

          default: admin_api_key_actor

        - `admin_api_key_id: string`

        - `ip_address: string`

        - `user_agent: string`

      - `ServiceAccountActor object`

        - `type: optional "service_account_actor"`

          default: service_account_actor

        - `ip_address: string`

        - `service_account_id: string`

        - `user_agent: string`

      - `ScimDirectorySyncActor object`

        - `type: optional "scim_directory_sync_actor"`

          default: scim_directory_sync_actor

        - `directory_id: string`

        - `workos_event_id: string`

        - `idp_connection_type: optional string or null`

      - `FederatedIdentityActor object`

        A federated external workload authenticated via a verified OIDC token.

        Carries the verified issuer, subject, and audience claims from the
        presented JWT.

        - `type: optional "federated_identity_actor"`

          default: federated_identity_actor

        - `issuer: string`

        - `subject: string`

        - `audience: optional array of string`

        - `ip_address: optional string or null`

        - `user_agent: optional string or null`

      - `FederatedActor object`

        An external identity asserted by a trusted provider — a cloud-provider
        gateway or a customer-registered federation issuer — acting without an
        Anthropic-provisioned account or service account.

        - `type: optional "federated_actor"`

          default: federated_actor

        - `provider: Aws or Azure or Gcp or Oidc`

          - `Aws object`

            Asserting party: the AWS account the organization is bound to.

            - `type: optional "aws"`

              default: aws

            - `account_id: string`

            - `signed_principal: string`

              The AWS-signed ARN of the IAM principal that requested the token.

          - `Azure object`

            Asserting party: the Azure subscription the organization is bound to.

            - `type: optional "azure"`

              default: azure

            - `subscription_id: string`

          - `Gcp object`

            Asserting party: the GCP project the organization is bound to.

            - `type: optional "gcp"`

              default: gcp

            - `project_number: string`

          - `Oidc object`

            Asserting party: a customer-registered OIDC federation issuer.

            - `type: optional "oidc"`

              default: oidc

            - `issuer: optional string or null`

              The federation issuer's URL. Null when the presented credential failed verification.

        - `ip_address: optional string or null`

        - `subject: optional string or null`

          The provider's verified identifier for the caller; its form depends on the provider.

        - `user_agent: optional string or null`

      - `AttestedDeviceActor object`

        An attested mobile device authenticated via Apple App Attest.

        - `type: optional "attested_device_actor"`

          default: attested_device_actor

        - `external_client_id: string`

        - `kid_hash: string`

        - `ip_address: optional string or null`

        - `user_agent: optional string or null`

    - `parent_organization_id: string`

      The parent organization whose admin roster was changed.

    - `role: string`

      The role the user now holds on the parent organization.

    - `user_id: string`

      The user whose parent-organization admin role was set.

    - `id: optional string`

      Unique identifier for the activity e.g. 'activity_abcd1234'

    - `created_at: optional string`

      When this activity occurred.

      format: date-time

    - `organization_id: optional string or null`

      Organization ID this activity is associated with

    - `organization_uuid: optional string or null`

      Organization UUID where the activity occurred. Null when the activity is not tied to an organization (for example, login and logout events or calls to the Compliance API).

  - `ParentOrganizationSettingsUpdated object`

    Parent organization settings were updated.

    - `type: optional "parent_organization_settings_updated"`

      default: parent_organization_settings_updated

    - `actor: APIActor or UserActor or UnauthenticatedUserActor or 9 more`

      - `APIActor object`

        - `type: optional "api_actor"`

          default: api_actor

        - `api_key_id: string`

        - `ip_address: string`

        - `user_agent: string`

      - `UserActor object`

        - `type: optional "user_actor"`

          default: user_actor

        - `email_address: string`

          format: email

        - `ip_address: string`

        - `user_agent: string`

        - `user_id: string`

      - `UnauthenticatedUserActor object`

        - `type: optional "unauthenticated_user_actor"`

          default: unauthenticated_user_actor

        - `ip_address: string`

        - `user_agent: string`

        - `unauthenticated_email_address: optional string or null`

          format: email

      - `AnthropicActor object`

        - `type: optional "anthropic_actor"`

          default: anthropic_actor

        - `email_address: optional string or null`

          format: email

      - `SystemActor object`

        Automated background processing performed by Anthropic systems, acting
        without a user or customer credential.

        - `type: optional "system_actor"`

          default: system_actor

        - `service: optional string or null`

          Name of the automated process that performed the action, when known.

      - `AgentActor object`

        An agent acting under its own identity rather than a user's.

        - `type: optional "agent_actor"`

          default: agent_actor

        - `agent_id: string`

          The agent's ID, such as "cagt_01HX...".

      - `AdminAPIKeyActor object`

        - `type: optional "admin_api_key_actor"`

          default: admin_api_key_actor

        - `admin_api_key_id: string`

        - `ip_address: string`

        - `user_agent: string`

      - `ServiceAccountActor object`

        - `type: optional "service_account_actor"`

          default: service_account_actor

        - `ip_address: string`

        - `service_account_id: string`

        - `user_agent: string`

      - `ScimDirectorySyncActor object`

        - `type: optional "scim_directory_sync_actor"`

          default: scim_directory_sync_actor

        - `directory_id: string`

        - `workos_event_id: string`

        - `idp_connection_type: optional string or null`

      - `FederatedIdentityActor object`

        A federated external workload authenticated via a verified OIDC token.

        Carries the verified issuer, subject, and audience claims from the
        presented JWT.

        - `type: optional "federated_identity_actor"`

          default: federated_identity_actor

        - `issuer: string`

        - `subject: string`

        - `audience: optional array of string`

        - `ip_address: optional string or null`

        - `user_agent: optional string or null`

      - `FederatedActor object`

        An external identity asserted by a trusted provider — a cloud-provider
        gateway or a customer-registered federation issuer — acting without an
        Anthropic-provisioned account or service account.

        - `type: optional "federated_actor"`

          default: federated_actor

        - `provider: Aws or Azure or Gcp or Oidc`

          - `Aws object`

            Asserting party: the AWS account the organization is bound to.

            - `type: optional "aws"`

              default: aws

            - `account_id: string`

            - `signed_principal: string`

              The AWS-signed ARN of the IAM principal that requested the token.

          - `Azure object`

            Asserting party: the Azure subscription the organization is bound to.

            - `type: optional "azure"`

              default: azure

            - `subscription_id: string`

          - `Gcp object`

            Asserting party: the GCP project the organization is bound to.

            - `type: optional "gcp"`

              default: gcp

            - `project_number: string`

          - `Oidc object`

            Asserting party: a customer-registered OIDC federation issuer.

            - `type: optional "oidc"`

              default: oidc

            - `issuer: optional string or null`

              The federation issuer's URL. Null when the presented credential failed verification.

        - `ip_address: optional string or null`

        - `subject: optional string or null`

          The provider's verified identifier for the caller; its form depends on the provider.

        - `user_agent: optional string or null`

      - `AttestedDeviceActor object`

        An attested mobile device authenticated via Apple App Attest.

        - `type: optional "attested_device_actor"`

          default: attested_device_actor

        - `external_client_id: string`

        - `kid_hash: string`

        - `ip_address: optional string or null`

        - `user_agent: optional string or null`

    - `parent_organization_id: string`

      The parent organization whose settings were updated.

    - `updates: array of Name or ClaudeForIntuneBrowserSSOEnabled or MicrosoftLoginDomains or ComplianceKeysDisabled`

      The setting changes applied in this update.

      - `Name object`

        The parent organization name setting was changed.

        - `type: optional "name"`

          default: name

        - `current_value: string`

          Setting value immediately after this change

        - `previous_value: string`

          Setting value immediately before this change

      - `ClaudeForIntuneBrowserSSOEnabled object`

        The parent organization setting that turns on browser single sign-on for Claude for Intune, for all of its organizations, was changed.

        - `type: optional "claude_for_intune_browser_sso_enabled"`

          default: claude_for_intune_browser_sso_enabled

        - `current_value: optional boolean or null`

          Whether the setting was on immediately after this change

        - `previous_value: optional boolean or null`

          Whether the setting was on immediately before this change

      - `MicrosoftLoginDomains object`

        The list of the parent organization's verified email domains for which Microsoft sign-in is enabled was changed.

        - `type: optional "microsoft_login_domains"`

          default: microsoft_login_domains

        - `current_value: optional array of string`

          The domains immediately after this change

        - `previous_value: optional array of string`

          The domains immediately before this change

      - `ComplianceKeysDisabled object`

        The parent organization setting that stops its owners and admins from creating API keys with compliance access was changed. Existing keys and the keys of its organizations aren't affected.

        - `type: optional "compliance_keys_disabled"`

          default: compliance_keys_disabled

        - `current_value: optional boolean or null`

          Whether the setting was on immediately after this change

        - `previous_value: optional boolean or null`

          Whether the setting was on immediately before this change

    - `id: optional string`

      Unique identifier for the activity e.g. 'activity_abcd1234'

    - `created_at: optional string`

      When this activity occurred.

      format: date-time

    - `organization_id: optional string or null`

      Organization ID this activity is associated with

    - `organization_uuid: optional string or null`

      Organization UUID where the activity occurred. Null when the activity is not tied to an organization (for example, login and logout events or calls to the Compliance API).

  - `PaymentMethodRemoved object`

    A saved payment method was removed from the organization.

    - `type: optional "payment_method_removed"`

      default: payment_method_removed

    - `actor: APIActor or UserActor or UnauthenticatedUserActor or 9 more`

      - `APIActor object`

        - `type: optional "api_actor"`

          default: api_actor

        - `api_key_id: string`

        - `ip_address: string`

        - `user_agent: string`

      - `UserActor object`

        - `type: optional "user_actor"`

          default: user_actor

        - `email_address: string`

          format: email

        - `ip_address: string`

        - `user_agent: string`

        - `user_id: string`

      - `UnauthenticatedUserActor object`

        - `type: optional "unauthenticated_user_actor"`

          default: unauthenticated_user_actor

        - `ip_address: string`

        - `user_agent: string`

        - `unauthenticated_email_address: optional string or null`

          format: email

      - `AnthropicActor object`

        - `type: optional "anthropic_actor"`

          default: anthropic_actor

        - `email_address: optional string or null`

          format: email

      - `SystemActor object`

        Automated background processing performed by Anthropic systems, acting
        without a user or customer credential.

        - `type: optional "system_actor"`

          default: system_actor

        - `service: optional string or null`

          Name of the automated process that performed the action, when known.

      - `AgentActor object`

        An agent acting under its own identity rather than a user's.

        - `type: optional "agent_actor"`

          default: agent_actor

        - `agent_id: string`

          The agent's ID, such as "cagt_01HX...".

      - `AdminAPIKeyActor object`

        - `type: optional "admin_api_key_actor"`

          default: admin_api_key_actor

        - `admin_api_key_id: string`

        - `ip_address: string`

        - `user_agent: string`

      - `ServiceAccountActor object`

        - `type: optional "service_account_actor"`

          default: service_account_actor

        - `ip_address: string`

        - `service_account_id: string`

        - `user_agent: string`

      - `ScimDirectorySyncActor object`

        - `type: optional "scim_directory_sync_actor"`

          default: scim_directory_sync_actor

        - `directory_id: string`

        - `workos_event_id: string`

        - `idp_connection_type: optional string or null`

      - `FederatedIdentityActor object`

        A federated external workload authenticated via a verified OIDC token.

        Carries the verified issuer, subject, and audience claims from the
        presented JWT.

        - `type: optional "federated_identity_actor"`

          default: federated_identity_actor

        - `issuer: string`

        - `subject: string`

        - `audience: optional array of string`

        - `ip_address: optional string or null`

        - `user_agent: optional string or null`

      - `FederatedActor object`

        An external identity asserted by a trusted provider — a cloud-provider
        gateway or a customer-registered federation issuer — acting without an
        Anthropic-provisioned account or service account.

        - `type: optional "federated_actor"`

          default: federated_actor

        - `provider: Aws or Azure or Gcp or Oidc`

          - `Aws object`

            Asserting party: the AWS account the organization is bound to.

            - `type: optional "aws"`

              default: aws

            - `account_id: string`

            - `signed_principal: string`

              The AWS-signed ARN of the IAM principal that requested the token.

          - `Azure object`

            Asserting party: the Azure subscription the organization is bound to.

            - `type: optional "azure"`

              default: azure

            - `subscription_id: string`

          - `Gcp object`

            Asserting party: the GCP project the organization is bound to.

            - `type: optional "gcp"`

              default: gcp

            - `project_number: string`

          - `Oidc object`

            Asserting party: a customer-registered OIDC federation issuer.

            - `type: optional "oidc"`

              default: oidc

            - `issuer: optional string or null`

              The federation issuer's URL. Null when the presented credential failed verification.

        - `ip_address: optional string or null`

        - `subject: optional string or null`

          The provider's verified identifier for the caller; its form depends on the provider.

        - `user_agent: optional string or null`

      - `AttestedDeviceActor object`

        An attested mobile device authenticated via Apple App Attest.

        - `type: optional "attested_device_actor"`

          default: attested_device_actor

        - `external_client_id: string`

        - `kid_hash: string`

        - `ip_address: optional string or null`

        - `user_agent: optional string or null`

    - `id: optional string`

      Unique identifier for the activity e.g. 'activity_abcd1234'

    - `created_at: optional string`

      When this activity occurred.

      format: date-time

    - `organization_id: optional string or null`

      Organization ID this activity is associated with

    - `organization_uuid: optional string or null`

      Organization UUID where the activity occurred. Null when the activity is not tied to an organization (for example, login and logout events or calls to the Compliance API).

  - `PaymentMethodUpdated object`

    The organization's default payment method was updated.

    - `type: optional "payment_method_updated"`

      default: payment_method_updated

    - `actor: APIActor or UserActor or UnauthenticatedUserActor or 9 more`

      - `APIActor object`

        - `type: optional "api_actor"`

          default: api_actor

        - `api_key_id: string`

        - `ip_address: string`

        - `user_agent: string`

      - `UserActor object`

        - `type: optional "user_actor"`

          default: user_actor

        - `email_address: string`

          format: email

        - `ip_address: string`

        - `user_agent: string`

        - `user_id: string`

      - `UnauthenticatedUserActor object`

        - `type: optional "unauthenticated_user_actor"`

          default: unauthenticated_user_actor

        - `ip_address: string`

        - `user_agent: string`

        - `unauthenticated_email_address: optional string or null`

          format: email

      - `AnthropicActor object`

        - `type: optional "anthropic_actor"`

          default: anthropic_actor

        - `email_address: optional string or null`

          format: email

      - `SystemActor object`

        Automated background processing performed by Anthropic systems, acting
        without a user or customer credential.

        - `type: optional "system_actor"`

          default: system_actor

        - `service: optional string or null`

          Name of the automated process that performed the action, when known.

      - `AgentActor object`

        An agent acting under its own identity rather than a user's.

        - `type: optional "agent_actor"`

          default: agent_actor

        - `agent_id: string`

          The agent's ID, such as "cagt_01HX...".

      - `AdminAPIKeyActor object`

        - `type: optional "admin_api_key_actor"`

          default: admin_api_key_actor

        - `admin_api_key_id: string`

        - `ip_address: string`

        - `user_agent: string`

      - `ServiceAccountActor object`

        - `type: optional "service_account_actor"`

          default: service_account_actor

        - `ip_address: string`

        - `service_account_id: string`

        - `user_agent: string`

      - `ScimDirectorySyncActor object`

        - `type: optional "scim_directory_sync_actor"`

          default: scim_directory_sync_actor

        - `directory_id: string`

        - `workos_event_id: string`

        - `idp_connection_type: optional string or null`

      - `FederatedIdentityActor object`

        A federated external workload authenticated via a verified OIDC token.

        Carries the verified issuer, subject, and audience claims from the
        presented JWT.

        - `type: optional "federated_identity_actor"`

          default: federated_identity_actor

        - `issuer: string`

        - `subject: string`

        - `audience: optional array of string`

        - `ip_address: optional string or null`

        - `user_agent: optional string or null`

      - `FederatedActor object`

        An external identity asserted by a trusted provider — a cloud-provider
        gateway or a customer-registered federation issuer — acting without an
        Anthropic-provisioned account or service account.

        - `type: optional "federated_actor"`

          default: federated_actor

        - `provider: Aws or Azure or Gcp or Oidc`

          - `Aws object`

            Asserting party: the AWS account the organization is bound to.

            - `type: optional "aws"`

              default: aws

            - `account_id: string`

            - `signed_principal: string`

              The AWS-signed ARN of the IAM principal that requested the token.

          - `Azure object`

            Asserting party: the Azure subscription the organization is bound to.

            - `type: optional "azure"`

              default: azure

            - `subscription_id: string`

          - `Gcp object`

            Asserting party: the GCP project the organization is bound to.

            - `type: optional "gcp"`

              default: gcp

            - `project_number: string`

          - `Oidc object`

            Asserting party: a customer-registered OIDC federation issuer.

            - `type: optional "oidc"`

              default: oidc

            - `issuer: optional string or null`

              The federation issuer's URL. Null when the presented credential failed verification.

        - `ip_address: optional string or null`

        - `subject: optional string or null`

          The provider's verified identifier for the caller; its form depends on the provider.

        - `user_agent: optional string or null`

      - `AttestedDeviceActor object`

        An attested mobile device authenticated via Apple App Attest.

        - `type: optional "attested_device_actor"`

          default: attested_device_actor

        - `external_client_id: string`

        - `kid_hash: string`

        - `ip_address: optional string or null`

        - `user_agent: optional string or null`

    - `id: optional string`

      Unique identifier for the activity e.g. 'activity_abcd1234'

    - `created_at: optional string`

      When this activity occurred.

      format: date-time

    - `organization_id: optional string or null`

      Organization ID this activity is associated with

    - `organization_uuid: optional string or null`

      Organization UUID where the activity occurred. Null when the activity is not tied to an organization (for example, login and logout events or calls to the Compliance API).

  - `PendingShareCreated object`

    A pending share of a project or skill was created for an email address that is not yet an organization member.

    - `type: optional "pending_share_created"`

      default: pending_share_created

    - `actor: APIActor or UserActor or UnauthenticatedUserActor or 9 more`

      - `APIActor object`

        - `type: optional "api_actor"`

          default: api_actor

        - `api_key_id: string`

        - `ip_address: string`

        - `user_agent: string`

      - `UserActor object`

        - `type: optional "user_actor"`

          default: user_actor

        - `email_address: string`

          format: email

        - `ip_address: string`

        - `user_agent: string`

        - `user_id: string`

      - `UnauthenticatedUserActor object`

        - `type: optional "unauthenticated_user_actor"`

          default: unauthenticated_user_actor

        - `ip_address: string`

        - `user_agent: string`

        - `unauthenticated_email_address: optional string or null`

          format: email

      - `AnthropicActor object`

        - `type: optional "anthropic_actor"`

          default: anthropic_actor

        - `email_address: optional string or null`

          format: email

      - `SystemActor object`

        Automated background processing performed by Anthropic systems, acting
        without a user or customer credential.

        - `type: optional "system_actor"`

          default: system_actor

        - `service: optional string or null`

          Name of the automated process that performed the action, when known.

      - `AgentActor object`

        An agent acting under its own identity rather than a user's.

        - `type: optional "agent_actor"`

          default: agent_actor

        - `agent_id: string`

          The agent's ID, such as "cagt_01HX...".

      - `AdminAPIKeyActor object`

        - `type: optional "admin_api_key_actor"`

          default: admin_api_key_actor

        - `admin_api_key_id: string`

        - `ip_address: string`

        - `user_agent: string`

      - `ServiceAccountActor object`

        - `type: optional "service_account_actor"`

          default: service_account_actor

        - `ip_address: string`

        - `service_account_id: string`

        - `user_agent: string`

      - `ScimDirectorySyncActor object`

        - `type: optional "scim_directory_sync_actor"`

          default: scim_directory_sync_actor

        - `directory_id: string`

        - `workos_event_id: string`

        - `idp_connection_type: optional string or null`

      - `FederatedIdentityActor object`

        A federated external workload authenticated via a verified OIDC token.

        Carries the verified issuer, subject, and audience claims from the
        presented JWT.

        - `type: optional "federated_identity_actor"`

          default: federated_identity_actor

        - `issuer: string`

        - `subject: string`

        - `audience: optional array of string`

        - `ip_address: optional string or null`

        - `user_agent: optional string or null`

      - `FederatedActor object`

        An external identity asserted by a trusted provider — a cloud-provider
        gateway or a customer-registered federation issuer — acting without an
        Anthropic-provisioned account or service account.

        - `type: optional "federated_actor"`

          default: federated_actor

        - `provider: Aws or Azure or Gcp or Oidc`

          - `Aws object`

            Asserting party: the AWS account the organization is bound to.

            - `type: optional "aws"`

              default: aws

            - `account_id: string`

            - `signed_principal: string`

              The AWS-signed ARN of the IAM principal that requested the token.

          - `Azure object`

            Asserting party: the Azure subscription the organization is bound to.

            - `type: optional "azure"`

              default: azure

            - `subscription_id: string`

          - `Gcp object`

            Asserting party: the GCP project the organization is bound to.

            - `type: optional "gcp"`

              default: gcp

            - `project_number: string`

          - `Oidc object`

            Asserting party: a customer-registered OIDC federation issuer.

            - `type: optional "oidc"`

              default: oidc

            - `issuer: optional string or null`

              The federation issuer's URL. Null when the presented credential failed verification.

        - `ip_address: optional string or null`

        - `subject: optional string or null`

          The provider's verified identifier for the caller; its form depends on the provider.

        - `user_agent: optional string or null`

      - `AttestedDeviceActor object`

        An attested mobile device authenticated via Apple App Attest.

        - `type: optional "attested_device_actor"`

          default: attested_device_actor

        - `external_client_id: string`

        - `kid_hash: string`

        - `ip_address: optional string or null`

        - `user_agent: optional string or null`

    - `invitee_email: string`

      Email address the share was created for.

    - `resource_id: string`

      Tagged ID of the resource being shared.

    - `resource_type: string`

      The type of resource being shared.

    - `role: string`

      The role that will be granted when the invitee joins the organization.

    - `id: optional string`

      Unique identifier for the activity e.g. 'activity_abcd1234'

    - `created_at: optional string`

      When this activity occurred.

      format: date-time

    - `organization_id: optional string or null`

      Organization ID this activity is associated with

    - `organization_uuid: optional string or null`

      Organization UUID where the activity occurred. Null when the activity is not tied to an organization (for example, login and logout events or calls to the Compliance API).

  - `PendingShareRevoked object`

    A pending share of a project or skill was revoked before the invitee joined the organization.

    - `type: optional "pending_share_revoked"`

      default: pending_share_revoked

    - `actor: APIActor or UserActor or UnauthenticatedUserActor or 9 more`

      - `APIActor object`

        - `type: optional "api_actor"`

          default: api_actor

        - `api_key_id: string`

        - `ip_address: string`

        - `user_agent: string`

      - `UserActor object`

        - `type: optional "user_actor"`

          default: user_actor

        - `email_address: string`

          format: email

        - `ip_address: string`

        - `user_agent: string`

        - `user_id: string`

      - `UnauthenticatedUserActor object`

        - `type: optional "unauthenticated_user_actor"`

          default: unauthenticated_user_actor

        - `ip_address: string`

        - `user_agent: string`

        - `unauthenticated_email_address: optional string or null`

          format: email

      - `AnthropicActor object`

        - `type: optional "anthropic_actor"`

          default: anthropic_actor

        - `email_address: optional string or null`

          format: email

      - `SystemActor object`

        Automated background processing performed by Anthropic systems, acting
        without a user or customer credential.

        - `type: optional "system_actor"`

          default: system_actor

        - `service: optional string or null`

          Name of the automated process that performed the action, when known.

      - `AgentActor object`

        An agent acting under its own identity rather than a user's.

        - `type: optional "agent_actor"`

          default: agent_actor

        - `agent_id: string`

          The agent's ID, such as "cagt_01HX...".

      - `AdminAPIKeyActor object`

        - `type: optional "admin_api_key_actor"`

          default: admin_api_key_actor

        - `admin_api_key_id: string`

        - `ip_address: string`

        - `user_agent: string`

      - `ServiceAccountActor object`

        - `type: optional "service_account_actor"`

          default: service_account_actor

        - `ip_address: string`

        - `service_account_id: string`

        - `user_agent: string`

      - `ScimDirectorySyncActor object`

        - `type: optional "scim_directory_sync_actor"`

          default: scim_directory_sync_actor

        - `directory_id: string`

        - `workos_event_id: string`

        - `idp_connection_type: optional string or null`

      - `FederatedIdentityActor object`

        A federated external workload authenticated via a verified OIDC token.

        Carries the verified issuer, subject, and audience claims from the
        presented JWT.

        - `type: optional "federated_identity_actor"`

          default: federated_identity_actor

        - `issuer: string`

        - `subject: string`

        - `audience: optional array of string`

        - `ip_address: optional string or null`

        - `user_agent: optional string or null`

      - `FederatedActor object`

        An external identity asserted by a trusted provider — a cloud-provider
        gateway or a customer-registered federation issuer — acting without an
        Anthropic-provisioned account or service account.

        - `type: optional "federated_actor"`

          default: federated_actor

        - `provider: Aws or Azure or Gcp or Oidc`

          - `Aws object`

            Asserting party: the AWS account the organization is bound to.

            - `type: optional "aws"`

              default: aws

            - `account_id: string`

            - `signed_principal: string`

              The AWS-signed ARN of the IAM principal that requested the token.

          - `Azure object`

            Asserting party: the Azure subscription the organization is bound to.

            - `type: optional "azure"`

              default: azure

            - `subscription_id: string`

          - `Gcp object`

            Asserting party: the GCP project the organization is bound to.

            - `type: optional "gcp"`

              default: gcp

            - `project_number: string`

          - `Oidc object`

            Asserting party: a customer-registered OIDC federation issuer.

            - `type: optional "oidc"`

              default: oidc

            - `issuer: optional string or null`

              The federation issuer's URL. Null when the presented credential failed verification.

        - `ip_address: optional string or null`

        - `subject: optional string or null`

          The provider's verified identifier for the caller; its form depends on the provider.

        - `user_agent: optional string or null`

      - `AttestedDeviceActor object`

        An attested mobile device authenticated via Apple App Attest.

        - `type: optional "attested_device_actor"`

          default: attested_device_actor

        - `external_client_id: string`

        - `kid_hash: string`

        - `ip_address: optional string or null`

        - `user_agent: optional string or null`

    - `invitee_email: string`

      Email address the share had been created for.

    - `resource_id: string`

      Tagged ID of the resource that was shared.

    - `resource_type: string`

      The type of resource that was shared.

    - `id: optional string`

      Unique identifier for the activity e.g. 'activity_abcd1234'

    - `created_at: optional string`

      When this activity occurred.

      format: date-time

    - `organization_id: optional string or null`

      Organization ID this activity is associated with

    - `organization_uuid: optional string or null`

      Organization UUID where the activity occurred. Null when the activity is not tied to an organization (for example, login and logout events or calls to the Compliance API).

  - `PhoneCodeSent object`

    User requested a phone verification code.

    - `type: optional "phone_code_sent"`

      default: phone_code_sent

    - `actor: APIActor or UserActor or UnauthenticatedUserActor or 9 more`

      - `APIActor object`

        - `type: optional "api_actor"`

          default: api_actor

        - `api_key_id: string`

        - `ip_address: string`

        - `user_agent: string`

      - `UserActor object`

        - `type: optional "user_actor"`

          default: user_actor

        - `email_address: string`

          format: email

        - `ip_address: string`

        - `user_agent: string`

        - `user_id: string`

      - `UnauthenticatedUserActor object`

        - `type: optional "unauthenticated_user_actor"`

          default: unauthenticated_user_actor

        - `ip_address: string`

        - `user_agent: string`

        - `unauthenticated_email_address: optional string or null`

          format: email

      - `AnthropicActor object`

        - `type: optional "anthropic_actor"`

          default: anthropic_actor

        - `email_address: optional string or null`

          format: email

      - `SystemActor object`

        Automated background processing performed by Anthropic systems, acting
        without a user or customer credential.

        - `type: optional "system_actor"`

          default: system_actor

        - `service: optional string or null`

          Name of the automated process that performed the action, when known.

      - `AgentActor object`

        An agent acting under its own identity rather than a user's.

        - `type: optional "agent_actor"`

          default: agent_actor

        - `agent_id: string`

          The agent's ID, such as "cagt_01HX...".

      - `AdminAPIKeyActor object`

        - `type: optional "admin_api_key_actor"`

          default: admin_api_key_actor

        - `admin_api_key_id: string`

        - `ip_address: string`

        - `user_agent: string`

      - `ServiceAccountActor object`

        - `type: optional "service_account_actor"`

          default: service_account_actor

        - `ip_address: string`

        - `service_account_id: string`

        - `user_agent: string`

      - `ScimDirectorySyncActor object`

        - `type: optional "scim_directory_sync_actor"`

          default: scim_directory_sync_actor

        - `directory_id: string`

        - `workos_event_id: string`

        - `idp_connection_type: optional string or null`

      - `FederatedIdentityActor object`

        A federated external workload authenticated via a verified OIDC token.

        Carries the verified issuer, subject, and audience claims from the
        presented JWT.

        - `type: optional "federated_identity_actor"`

          default: federated_identity_actor

        - `issuer: string`

        - `subject: string`

        - `audience: optional array of string`

        - `ip_address: optional string or null`

        - `user_agent: optional string or null`

      - `FederatedActor object`

        An external identity asserted by a trusted provider — a cloud-provider
        gateway or a customer-registered federation issuer — acting without an
        Anthropic-provisioned account or service account.

        - `type: optional "federated_actor"`

          default: federated_actor

        - `provider: Aws or Azure or Gcp or Oidc`

          - `Aws object`

            Asserting party: the AWS account the organization is bound to.

            - `type: optional "aws"`

              default: aws

            - `account_id: string`

            - `signed_principal: string`

              The AWS-signed ARN of the IAM principal that requested the token.

          - `Azure object`

            Asserting party: the Azure subscription the organization is bound to.

            - `type: optional "azure"`

              default: azure

            - `subscription_id: string`

          - `Gcp object`

            Asserting party: the GCP project the organization is bound to.

            - `type: optional "gcp"`

              default: gcp

            - `project_number: string`

          - `Oidc object`

            Asserting party: a customer-registered OIDC federation issuer.

            - `type: optional "oidc"`

              default: oidc

            - `issuer: optional string or null`

              The federation issuer's URL. Null when the presented credential failed verification.

        - `ip_address: optional string or null`

        - `subject: optional string or null`

          The provider's verified identifier for the caller; its form depends on the provider.

        - `user_agent: optional string or null`

      - `AttestedDeviceActor object`

        An attested mobile device authenticated via Apple App Attest.

        - `type: optional "attested_device_actor"`

          default: attested_device_actor

        - `external_client_id: string`

        - `kid_hash: string`

        - `ip_address: optional string or null`

        - `user_agent: optional string or null`

    - `id: optional string`

      Unique identifier for the activity e.g. 'activity_abcd1234'

    - `created_at: optional string`

      When this activity occurred.

      format: date-time

    - `organization_id: optional string or null`

      Organization ID this activity is associated with

    - `organization_uuid: optional string or null`

      Organization UUID where the activity occurred. Null when the activity is not tied to an organization (for example, login and logout events or calls to the Compliance API).

  - `PhoneCodeVerified object`

    User successfully verified their phone code.

    - `type: optional "phone_code_verified"`

      default: phone_code_verified

    - `actor: APIActor or UserActor or UnauthenticatedUserActor or 9 more`

      - `APIActor object`

        - `type: optional "api_actor"`

          default: api_actor

        - `api_key_id: string`

        - `ip_address: string`

        - `user_agent: string`

      - `UserActor object`

        - `type: optional "user_actor"`

          default: user_actor

        - `email_address: string`

          format: email

        - `ip_address: string`

        - `user_agent: string`

        - `user_id: string`

      - `UnauthenticatedUserActor object`

        - `type: optional "unauthenticated_user_actor"`

          default: unauthenticated_user_actor

        - `ip_address: string`

        - `user_agent: string`

        - `unauthenticated_email_address: optional string or null`

          format: email

      - `AnthropicActor object`

        - `type: optional "anthropic_actor"`

          default: anthropic_actor

        - `email_address: optional string or null`

          format: email

      - `SystemActor object`

        Automated background processing performed by Anthropic systems, acting
        without a user or customer credential.

        - `type: optional "system_actor"`

          default: system_actor

        - `service: optional string or null`

          Name of the automated process that performed the action, when known.

      - `AgentActor object`

        An agent acting under its own identity rather than a user's.

        - `type: optional "agent_actor"`

          default: agent_actor

        - `agent_id: string`

          The agent's ID, such as "cagt_01HX...".

      - `AdminAPIKeyActor object`

        - `type: optional "admin_api_key_actor"`

          default: admin_api_key_actor

        - `admin_api_key_id: string`

        - `ip_address: string`

        - `user_agent: string`

      - `ServiceAccountActor object`

        - `type: optional "service_account_actor"`

          default: service_account_actor

        - `ip_address: string`

        - `service_account_id: string`

        - `user_agent: string`

      - `ScimDirectorySyncActor object`

        - `type: optional "scim_directory_sync_actor"`

          default: scim_directory_sync_actor

        - `directory_id: string`

        - `workos_event_id: string`

        - `idp_connection_type: optional string or null`

      - `FederatedIdentityActor object`

        A federated external workload authenticated via a verified OIDC token.

        Carries the verified issuer, subject, and audience claims from the
        presented JWT.

        - `type: optional "federated_identity_actor"`

          default: federated_identity_actor

        - `issuer: string`

        - `subject: string`

        - `audience: optional array of string`

        - `ip_address: optional string or null`

        - `user_agent: optional string or null`

      - `FederatedActor object`

        An external identity asserted by a trusted provider — a cloud-provider
        gateway or a customer-registered federation issuer — acting without an
        Anthropic-provisioned account or service account.

        - `type: optional "federated_actor"`

          default: federated_actor

        - `provider: Aws or Azure or Gcp or Oidc`

          - `Aws object`

            Asserting party: the AWS account the organization is bound to.

            - `type: optional "aws"`

              default: aws

            - `account_id: string`

            - `signed_principal: string`

              The AWS-signed ARN of the IAM principal that requested the token.

          - `Azure object`

            Asserting party: the Azure subscription the organization is bound to.

            - `type: optional "azure"`

              default: azure

            - `subscription_id: string`

          - `Gcp object`

            Asserting party: the GCP project the organization is bound to.

            - `type: optional "gcp"`

              default: gcp

            - `project_number: string`

          - `Oidc object`

            Asserting party: a customer-registered OIDC federation issuer.

            - `type: optional "oidc"`

              default: oidc

            - `issuer: optional string or null`

              The federation issuer's URL. Null when the presented credential failed verification.

        - `ip_address: optional string or null`

        - `subject: optional string or null`

          The provider's verified identifier for the caller; its form depends on the provider.

        - `user_agent: optional string or null`

      - `AttestedDeviceActor object`

        An attested mobile device authenticated via Apple App Attest.

        - `type: optional "attested_device_actor"`

          default: attested_device_actor

        - `external_client_id: string`

        - `kid_hash: string`

        - `ip_address: optional string or null`

        - `user_agent: optional string or null`

    - `id: optional string`

      Unique identifier for the activity e.g. 'activity_abcd1234'

    - `created_at: optional string`

      When this activity occurred.

      format: date-time

    - `organization_id: optional string or null`

      Organization ID this activity is associated with

    - `organization_uuid: optional string or null`

      Organization UUID where the activity occurred. Null when the activity is not tied to an organization (for example, login and logout events or calls to the Compliance API).

  - `PlatformAgentArchived object`

    An agent was archived on the API platform.

    - `type: optional "platform_agent_archived"`

      default: platform_agent_archived

    - `actor: APIActor or UserActor or UnauthenticatedUserActor or 9 more`

      - `APIActor object`

        - `type: optional "api_actor"`

          default: api_actor

        - `api_key_id: string`

        - `ip_address: string`

        - `user_agent: string`

      - `UserActor object`

        - `type: optional "user_actor"`

          default: user_actor

        - `email_address: string`

          format: email

        - `ip_address: string`

        - `user_agent: string`

        - `user_id: string`

      - `UnauthenticatedUserActor object`

        - `type: optional "unauthenticated_user_actor"`

          default: unauthenticated_user_actor

        - `ip_address: string`

        - `user_agent: string`

        - `unauthenticated_email_address: optional string or null`

          format: email

      - `AnthropicActor object`

        - `type: optional "anthropic_actor"`

          default: anthropic_actor

        - `email_address: optional string or null`

          format: email

      - `SystemActor object`

        Automated background processing performed by Anthropic systems, acting
        without a user or customer credential.

        - `type: optional "system_actor"`

          default: system_actor

        - `service: optional string or null`

          Name of the automated process that performed the action, when known.

      - `AgentActor object`

        An agent acting under its own identity rather than a user's.

        - `type: optional "agent_actor"`

          default: agent_actor

        - `agent_id: string`

          The agent's ID, such as "cagt_01HX...".

      - `AdminAPIKeyActor object`

        - `type: optional "admin_api_key_actor"`

          default: admin_api_key_actor

        - `admin_api_key_id: string`

        - `ip_address: string`

        - `user_agent: string`

      - `ServiceAccountActor object`

        - `type: optional "service_account_actor"`

          default: service_account_actor

        - `ip_address: string`

        - `service_account_id: string`

        - `user_agent: string`

      - `ScimDirectorySyncActor object`

        - `type: optional "scim_directory_sync_actor"`

          default: scim_directory_sync_actor

        - `directory_id: string`

        - `workos_event_id: string`

        - `idp_connection_type: optional string or null`

      - `FederatedIdentityActor object`

        A federated external workload authenticated via a verified OIDC token.

        Carries the verified issuer, subject, and audience claims from the
        presented JWT.

        - `type: optional "federated_identity_actor"`

          default: federated_identity_actor

        - `issuer: string`

        - `subject: string`

        - `audience: optional array of string`

        - `ip_address: optional string or null`

        - `user_agent: optional string or null`

      - `FederatedActor object`

        An external identity asserted by a trusted provider — a cloud-provider
        gateway or a customer-registered federation issuer — acting without an
        Anthropic-provisioned account or service account.

        - `type: optional "federated_actor"`

          default: federated_actor

        - `provider: Aws or Azure or Gcp or Oidc`

          - `Aws object`

            Asserting party: the AWS account the organization is bound to.

            - `type: optional "aws"`

              default: aws

            - `account_id: string`

            - `signed_principal: string`

              The AWS-signed ARN of the IAM principal that requested the token.

          - `Azure object`

            Asserting party: the Azure subscription the organization is bound to.

            - `type: optional "azure"`

              default: azure

            - `subscription_id: string`

          - `Gcp object`

            Asserting party: the GCP project the organization is bound to.

            - `type: optional "gcp"`

              default: gcp

            - `project_number: string`

          - `Oidc object`

            Asserting party: a customer-registered OIDC federation issuer.

            - `type: optional "oidc"`

              default: oidc

            - `issuer: optional string or null`

              The federation issuer's URL. Null when the presented credential failed verification.

        - `ip_address: optional string or null`

        - `subject: optional string or null`

          The provider's verified identifier for the caller; its form depends on the provider.

        - `user_agent: optional string or null`

      - `AttestedDeviceActor object`

        An attested mobile device authenticated via Apple App Attest.

        - `type: optional "attested_device_actor"`

          default: attested_device_actor

        - `external_client_id: string`

        - `kid_hash: string`

        - `ip_address: optional string or null`

        - `user_agent: optional string or null`

    - `agent_id: string`

      The agent that was archived, e.g. "agent_01HX...".

    - `id: optional string`

      Unique identifier for the activity e.g. 'activity_abcd1234'

    - `created_at: optional string`

      When this activity occurred.

      format: date-time

    - `organization_id: optional string or null`

      Organization ID this activity is associated with

    - `organization_uuid: optional string or null`

      Organization UUID where the activity occurred. Null when the activity is not tied to an organization (for example, login and logout events or calls to the Compliance API).

    - `workspace_id: optional string or null`

      Tagged workspace ID, e.g. "wrkspc_01HX...". Optional because org-scoped credentials may not resolve a workspace at request time.

  - `PlatformAgentCreated object`

    An agent was created on the API platform.

    - `type: optional "platform_agent_created"`

      default: platform_agent_created

    - `actor: APIActor or UserActor or UnauthenticatedUserActor or 9 more`

      - `APIActor object`

        - `type: optional "api_actor"`

          default: api_actor

        - `api_key_id: string`

        - `ip_address: string`

        - `user_agent: string`

      - `UserActor object`

        - `type: optional "user_actor"`

          default: user_actor

        - `email_address: string`

          format: email

        - `ip_address: string`

        - `user_agent: string`

        - `user_id: string`

      - `UnauthenticatedUserActor object`

        - `type: optional "unauthenticated_user_actor"`

          default: unauthenticated_user_actor

        - `ip_address: string`

        - `user_agent: string`

        - `unauthenticated_email_address: optional string or null`

          format: email

      - `AnthropicActor object`

        - `type: optional "anthropic_actor"`

          default: anthropic_actor

        - `email_address: optional string or null`

          format: email

      - `SystemActor object`

        Automated background processing performed by Anthropic systems, acting
        without a user or customer credential.

        - `type: optional "system_actor"`

          default: system_actor

        - `service: optional string or null`

          Name of the automated process that performed the action, when known.

      - `AgentActor object`

        An agent acting under its own identity rather than a user's.

        - `type: optional "agent_actor"`

          default: agent_actor

        - `agent_id: string`

          The agent's ID, such as "cagt_01HX...".

      - `AdminAPIKeyActor object`

        - `type: optional "admin_api_key_actor"`

          default: admin_api_key_actor

        - `admin_api_key_id: string`

        - `ip_address: string`

        - `user_agent: string`

      - `ServiceAccountActor object`

        - `type: optional "service_account_actor"`

          default: service_account_actor

        - `ip_address: string`

        - `service_account_id: string`

        - `user_agent: string`

      - `ScimDirectorySyncActor object`

        - `type: optional "scim_directory_sync_actor"`

          default: scim_directory_sync_actor

        - `directory_id: string`

        - `workos_event_id: string`

        - `idp_connection_type: optional string or null`

      - `FederatedIdentityActor object`

        A federated external workload authenticated via a verified OIDC token.

        Carries the verified issuer, subject, and audience claims from the
        presented JWT.

        - `type: optional "federated_identity_actor"`

          default: federated_identity_actor

        - `issuer: string`

        - `subject: string`

        - `audience: optional array of string`

        - `ip_address: optional string or null`

        - `user_agent: optional string or null`

      - `FederatedActor object`

        An external identity asserted by a trusted provider — a cloud-provider
        gateway or a customer-registered federation issuer — acting without an
        Anthropic-provisioned account or service account.

        - `type: optional "federated_actor"`

          default: federated_actor

        - `provider: Aws or Azure or Gcp or Oidc`

          - `Aws object`

            Asserting party: the AWS account the organization is bound to.

            - `type: optional "aws"`

              default: aws

            - `account_id: string`

            - `signed_principal: string`

              The AWS-signed ARN of the IAM principal that requested the token.

          - `Azure object`

            Asserting party: the Azure subscription the organization is bound to.

            - `type: optional "azure"`

              default: azure

            - `subscription_id: string`

          - `Gcp object`

            Asserting party: the GCP project the organization is bound to.

            - `type: optional "gcp"`

              default: gcp

            - `project_number: string`

          - `Oidc object`

            Asserting party: a customer-registered OIDC federation issuer.

            - `type: optional "oidc"`

              default: oidc

            - `issuer: optional string or null`

              The federation issuer's URL. Null when the presented credential failed verification.

        - `ip_address: optional string or null`

        - `subject: optional string or null`

          The provider's verified identifier for the caller; its form depends on the provider.

        - `user_agent: optional string or null`

      - `AttestedDeviceActor object`

        An attested mobile device authenticated via Apple App Attest.

        - `type: optional "attested_device_actor"`

          default: attested_device_actor

        - `external_client_id: string`

        - `kid_hash: string`

        - `ip_address: optional string or null`

        - `user_agent: optional string or null`

    - `agent_id: string`

      The agent that was created, e.g. "agent_01HX...".

    - `id: optional string`

      Unique identifier for the activity e.g. 'activity_abcd1234'

    - `created_at: optional string`

      When this activity occurred.

      format: date-time

    - `organization_id: optional string or null`

      Organization ID this activity is associated with

    - `organization_uuid: optional string or null`

      Organization UUID where the activity occurred. Null when the activity is not tied to an organization (for example, login and logout events or calls to the Compliance API).

    - `workspace_id: optional string or null`

      Tagged workspace ID, e.g. "wrkspc_01HX...". Optional because org-scoped credentials may not resolve a workspace at request time.

  - `PlatformAgentDeleted object`

    An agent was deleted from the API platform.

    - `type: optional "platform_agent_deleted"`

      default: platform_agent_deleted

    - `actor: APIActor or UserActor or UnauthenticatedUserActor or 9 more`

      - `APIActor object`

        - `type: optional "api_actor"`

          default: api_actor

        - `api_key_id: string`

        - `ip_address: string`

        - `user_agent: string`

      - `UserActor object`

        - `type: optional "user_actor"`

          default: user_actor

        - `email_address: string`

          format: email

        - `ip_address: string`

        - `user_agent: string`

        - `user_id: string`

      - `UnauthenticatedUserActor object`

        - `type: optional "unauthenticated_user_actor"`

          default: unauthenticated_user_actor

        - `ip_address: string`

        - `user_agent: string`

        - `unauthenticated_email_address: optional string or null`

          format: email

      - `AnthropicActor object`

        - `type: optional "anthropic_actor"`

          default: anthropic_actor

        - `email_address: optional string or null`

          format: email

      - `SystemActor object`

        Automated background processing performed by Anthropic systems, acting
        without a user or customer credential.

        - `type: optional "system_actor"`

          default: system_actor

        - `service: optional string or null`

          Name of the automated process that performed the action, when known.

      - `AgentActor object`

        An agent acting under its own identity rather than a user's.

        - `type: optional "agent_actor"`

          default: agent_actor

        - `agent_id: string`

          The agent's ID, such as "cagt_01HX...".

      - `AdminAPIKeyActor object`

        - `type: optional "admin_api_key_actor"`

          default: admin_api_key_actor

        - `admin_api_key_id: string`

        - `ip_address: string`

        - `user_agent: string`

      - `ServiceAccountActor object`

        - `type: optional "service_account_actor"`

          default: service_account_actor

        - `ip_address: string`

        - `service_account_id: string`

        - `user_agent: string`

      - `ScimDirectorySyncActor object`

        - `type: optional "scim_directory_sync_actor"`

          default: scim_directory_sync_actor

        - `directory_id: string`

        - `workos_event_id: string`

        - `idp_connection_type: optional string or null`

      - `FederatedIdentityActor object`

        A federated external workload authenticated via a verified OIDC token.

        Carries the verified issuer, subject, and audience claims from the
        presented JWT.

        - `type: optional "federated_identity_actor"`

          default: federated_identity_actor

        - `issuer: string`

        - `subject: string`

        - `audience: optional array of string`

        - `ip_address: optional string or null`

        - `user_agent: optional string or null`

      - `FederatedActor object`

        An external identity asserted by a trusted provider — a cloud-provider
        gateway or a customer-registered federation issuer — acting without an
        Anthropic-provisioned account or service account.

        - `type: optional "federated_actor"`

          default: federated_actor

        - `provider: Aws or Azure or Gcp or Oidc`

          - `Aws object`

            Asserting party: the AWS account the organization is bound to.

            - `type: optional "aws"`

              default: aws

            - `account_id: string`

            - `signed_principal: string`

              The AWS-signed ARN of the IAM principal that requested the token.

          - `Azure object`

            Asserting party: the Azure subscription the organization is bound to.

            - `type: optional "azure"`

              default: azure

            - `subscription_id: string`

          - `Gcp object`

            Asserting party: the GCP project the organization is bound to.

            - `type: optional "gcp"`

              default: gcp

            - `project_number: string`

          - `Oidc object`

            Asserting party: a customer-registered OIDC federation issuer.

            - `type: optional "oidc"`

              default: oidc

            - `issuer: optional string or null`

              The federation issuer's URL. Null when the presented credential failed verification.

        - `ip_address: optional string or null`

        - `subject: optional string or null`

          The provider's verified identifier for the caller; its form depends on the provider.

        - `user_agent: optional string or null`

      - `AttestedDeviceActor object`

        An attested mobile device authenticated via Apple App Attest.

        - `type: optional "attested_device_actor"`

          default: attested_device_actor

        - `external_client_id: string`

        - `kid_hash: string`

        - `ip_address: optional string or null`

        - `user_agent: optional string or null`

    - `agent_id: string`

      The agent that was deleted, e.g. "agent_01HX...".

    - `id: optional string`

      Unique identifier for the activity e.g. 'activity_abcd1234'

    - `created_at: optional string`

      When this activity occurred.

      format: date-time

    - `organization_id: optional string or null`

      Organization ID this activity is associated with

    - `organization_uuid: optional string or null`

      Organization UUID where the activity occurred. Null when the activity is not tied to an organization (for example, login and logout events or calls to the Compliance API).

    - `workspace_id: optional string or null`

      Tagged workspace ID, e.g. "wrkspc_01HX...". Optional because org-scoped credentials may not resolve a workspace at request time.

  - `PlatformAgentDeploymentArchived object`

    An agent deployment was archived on the API platform.

    - `type: optional "platform_agent_deployment_archived"`

      default: platform_agent_deployment_archived

    - `actor: APIActor or UserActor or UnauthenticatedUserActor or 9 more`

      - `APIActor object`

        - `type: optional "api_actor"`

          default: api_actor

        - `api_key_id: string`

        - `ip_address: string`

        - `user_agent: string`

      - `UserActor object`

        - `type: optional "user_actor"`

          default: user_actor

        - `email_address: string`

          format: email

        - `ip_address: string`

        - `user_agent: string`

        - `user_id: string`

      - `UnauthenticatedUserActor object`

        - `type: optional "unauthenticated_user_actor"`

          default: unauthenticated_user_actor

        - `ip_address: string`

        - `user_agent: string`

        - `unauthenticated_email_address: optional string or null`

          format: email

      - `AnthropicActor object`

        - `type: optional "anthropic_actor"`

          default: anthropic_actor

        - `email_address: optional string or null`

          format: email

      - `SystemActor object`

        Automated background processing performed by Anthropic systems, acting
        without a user or customer credential.

        - `type: optional "system_actor"`

          default: system_actor

        - `service: optional string or null`

          Name of the automated process that performed the action, when known.

      - `AgentActor object`

        An agent acting under its own identity rather than a user's.

        - `type: optional "agent_actor"`

          default: agent_actor

        - `agent_id: string`

          The agent's ID, such as "cagt_01HX...".

      - `AdminAPIKeyActor object`

        - `type: optional "admin_api_key_actor"`

          default: admin_api_key_actor

        - `admin_api_key_id: string`

        - `ip_address: string`

        - `user_agent: string`

      - `ServiceAccountActor object`

        - `type: optional "service_account_actor"`

          default: service_account_actor

        - `ip_address: string`

        - `service_account_id: string`

        - `user_agent: string`

      - `ScimDirectorySyncActor object`

        - `type: optional "scim_directory_sync_actor"`

          default: scim_directory_sync_actor

        - `directory_id: string`

        - `workos_event_id: string`

        - `idp_connection_type: optional string or null`

      - `FederatedIdentityActor object`

        A federated external workload authenticated via a verified OIDC token.

        Carries the verified issuer, subject, and audience claims from the
        presented JWT.

        - `type: optional "federated_identity_actor"`

          default: federated_identity_actor

        - `issuer: string`

        - `subject: string`

        - `audience: optional array of string`

        - `ip_address: optional string or null`

        - `user_agent: optional string or null`

      - `FederatedActor object`

        An external identity asserted by a trusted provider — a cloud-provider
        gateway or a customer-registered federation issuer — acting without an
        Anthropic-provisioned account or service account.

        - `type: optional "federated_actor"`

          default: federated_actor

        - `provider: Aws or Azure or Gcp or Oidc`

          - `Aws object`

            Asserting party: the AWS account the organization is bound to.

            - `type: optional "aws"`

              default: aws

            - `account_id: string`

            - `signed_principal: string`

              The AWS-signed ARN of the IAM principal that requested the token.

          - `Azure object`

            Asserting party: the Azure subscription the organization is bound to.

            - `type: optional "azure"`

              default: azure

            - `subscription_id: string`

          - `Gcp object`

            Asserting party: the GCP project the organization is bound to.

            - `type: optional "gcp"`

              default: gcp

            - `project_number: string`

          - `Oidc object`

            Asserting party: a customer-registered OIDC federation issuer.

            - `type: optional "oidc"`

              default: oidc

            - `issuer: optional string or null`

              The federation issuer's URL. Null when the presented credential failed verification.

        - `ip_address: optional string or null`

        - `subject: optional string or null`

          The provider's verified identifier for the caller; its form depends on the provider.

        - `user_agent: optional string or null`

      - `AttestedDeviceActor object`

        An attested mobile device authenticated via Apple App Attest.

        - `type: optional "attested_device_actor"`

          default: attested_device_actor

        - `external_client_id: string`

        - `kid_hash: string`

        - `ip_address: optional string or null`

        - `user_agent: optional string or null`

    - `deployment_id: string`

      The agent deployment that was archived, e.g. "depl_01HX...".

    - `id: optional string`

      Unique identifier for the activity e.g. 'activity_abcd1234'

    - `created_at: optional string`

      When this activity occurred.

      format: date-time

    - `organization_id: optional string or null`

      Organization ID this activity is associated with

    - `organization_uuid: optional string or null`

      Organization UUID where the activity occurred. Null when the activity is not tied to an organization (for example, login and logout events or calls to the Compliance API).

    - `workspace_id: optional string or null`

      Tagged workspace ID, e.g. "wrkspc_01HX...". Optional because org-scoped credentials may not resolve a workspace at request time.

  - `PlatformAgentDeploymentCreated object`

    An agent deployment was created on the API platform.

    - `type: optional "platform_agent_deployment_created"`

      default: platform_agent_deployment_created

    - `actor: APIActor or UserActor or UnauthenticatedUserActor or 9 more`

      - `APIActor object`

        - `type: optional "api_actor"`

          default: api_actor

        - `api_key_id: string`

        - `ip_address: string`

        - `user_agent: string`

      - `UserActor object`

        - `type: optional "user_actor"`

          default: user_actor

        - `email_address: string`

          format: email

        - `ip_address: string`

        - `user_agent: string`

        - `user_id: string`

      - `UnauthenticatedUserActor object`

        - `type: optional "unauthenticated_user_actor"`

          default: unauthenticated_user_actor

        - `ip_address: string`

        - `user_agent: string`

        - `unauthenticated_email_address: optional string or null`

          format: email

      - `AnthropicActor object`

        - `type: optional "anthropic_actor"`

          default: anthropic_actor

        - `email_address: optional string or null`

          format: email

      - `SystemActor object`

        Automated background processing performed by Anthropic systems, acting
        without a user or customer credential.

        - `type: optional "system_actor"`

          default: system_actor

        - `service: optional string or null`

          Name of the automated process that performed the action, when known.

      - `AgentActor object`

        An agent acting under its own identity rather than a user's.

        - `type: optional "agent_actor"`

          default: agent_actor

        - `agent_id: string`

          The agent's ID, such as "cagt_01HX...".

      - `AdminAPIKeyActor object`

        - `type: optional "admin_api_key_actor"`

          default: admin_api_key_actor

        - `admin_api_key_id: string`

        - `ip_address: string`

        - `user_agent: string`

      - `ServiceAccountActor object`

        - `type: optional "service_account_actor"`

          default: service_account_actor

        - `ip_address: string`

        - `service_account_id: string`

        - `user_agent: string`

      - `ScimDirectorySyncActor object`

        - `type: optional "scim_directory_sync_actor"`

          default: scim_directory_sync_actor

        - `directory_id: string`

        - `workos_event_id: string`

        - `idp_connection_type: optional string or null`

      - `FederatedIdentityActor object`

        A federated external workload authenticated via a verified OIDC token.

        Carries the verified issuer, subject, and audience claims from the
        presented JWT.

        - `type: optional "federated_identity_actor"`

          default: federated_identity_actor

        - `issuer: string`

        - `subject: string`

        - `audience: optional array of string`

        - `ip_address: optional string or null`

        - `user_agent: optional string or null`

      - `FederatedActor object`

        An external identity asserted by a trusted provider — a cloud-provider
        gateway or a customer-registered federation issuer — acting without an
        Anthropic-provisioned account or service account.

        - `type: optional "federated_actor"`

          default: federated_actor

        - `provider: Aws or Azure or Gcp or Oidc`

          - `Aws object`

            Asserting party: the AWS account the organization is bound to.

            - `type: optional "aws"`

              default: aws

            - `account_id: string`

            - `signed_principal: string`

              The AWS-signed ARN of the IAM principal that requested the token.

          - `Azure object`

            Asserting party: the Azure subscription the organization is bound to.

            - `type: optional "azure"`

              default: azure

            - `subscription_id: string`

          - `Gcp object`

            Asserting party: the GCP project the organization is bound to.

            - `type: optional "gcp"`

              default: gcp

            - `project_number: string`

          - `Oidc object`

            Asserting party: a customer-registered OIDC federation issuer.

            - `type: optional "oidc"`

              default: oidc

            - `issuer: optional string or null`

              The federation issuer's URL. Null when the presented credential failed verification.

        - `ip_address: optional string or null`

        - `subject: optional string or null`

          The provider's verified identifier for the caller; its form depends on the provider.

        - `user_agent: optional string or null`

      - `AttestedDeviceActor object`

        An attested mobile device authenticated via Apple App Attest.

        - `type: optional "attested_device_actor"`

          default: attested_device_actor

        - `external_client_id: string`

        - `kid_hash: string`

        - `ip_address: optional string or null`

        - `user_agent: optional string or null`

    - `deployment_id: string`

      The agent deployment that was created, e.g. "depl_01HX...".

    - `id: optional string`

      Unique identifier for the activity e.g. 'activity_abcd1234'

    - `created_at: optional string`

      When this activity occurred.

      format: date-time

    - `organization_id: optional string or null`

      Organization ID this activity is associated with

    - `organization_uuid: optional string or null`

      Organization UUID where the activity occurred. Null when the activity is not tied to an organization (for example, login and logout events or calls to the Compliance API).

    - `workspace_id: optional string or null`

      Tagged workspace ID, e.g. "wrkspc_01HX...". Optional because org-scoped credentials may not resolve a workspace at request time.

  - `PlatformAgentDeploymentDeleted object`

    An agent deployment was deleted from the API platform.

    - `type: optional "platform_agent_deployment_deleted"`

      default: platform_agent_deployment_deleted

    - `actor: APIActor or UserActor or UnauthenticatedUserActor or 9 more`

      - `APIActor object`

        - `type: optional "api_actor"`

          default: api_actor

        - `api_key_id: string`

        - `ip_address: string`

        - `user_agent: string`

      - `UserActor object`

        - `type: optional "user_actor"`

          default: user_actor

        - `email_address: string`

          format: email

        - `ip_address: string`

        - `user_agent: string`

        - `user_id: string`

      - `UnauthenticatedUserActor object`

        - `type: optional "unauthenticated_user_actor"`

          default: unauthenticated_user_actor

        - `ip_address: string`

        - `user_agent: string`

        - `unauthenticated_email_address: optional string or null`

          format: email

      - `AnthropicActor object`

        - `type: optional "anthropic_actor"`

          default: anthropic_actor

        - `email_address: optional string or null`

          format: email

      - `SystemActor object`

        Automated background processing performed by Anthropic systems, acting
        without a user or customer credential.

        - `type: optional "system_actor"`

          default: system_actor

        - `service: optional string or null`

          Name of the automated process that performed the action, when known.

      - `AgentActor object`

        An agent acting under its own identity rather than a user's.

        - `type: optional "agent_actor"`

          default: agent_actor

        - `agent_id: string`

          The agent's ID, such as "cagt_01HX...".

      - `AdminAPIKeyActor object`

        - `type: optional "admin_api_key_actor"`

          default: admin_api_key_actor

        - `admin_api_key_id: string`

        - `ip_address: string`

        - `user_agent: string`

      - `ServiceAccountActor object`

        - `type: optional "service_account_actor"`

          default: service_account_actor

        - `ip_address: string`

        - `service_account_id: string`

        - `user_agent: string`

      - `ScimDirectorySyncActor object`

        - `type: optional "scim_directory_sync_actor"`

          default: scim_directory_sync_actor

        - `directory_id: string`

        - `workos_event_id: string`

        - `idp_connection_type: optional string or null`

      - `FederatedIdentityActor object`

        A federated external workload authenticated via a verified OIDC token.

        Carries the verified issuer, subject, and audience claims from the
        presented JWT.

        - `type: optional "federated_identity_actor"`

          default: federated_identity_actor

        - `issuer: string`

        - `subject: string`

        - `audience: optional array of string`

        - `ip_address: optional string or null`

        - `user_agent: optional string or null`

      - `FederatedActor object`

        An external identity asserted by a trusted provider — a cloud-provider
        gateway or a customer-registered federation issuer — acting without an
        Anthropic-provisioned account or service account.

        - `type: optional "federated_actor"`

          default: federated_actor

        - `provider: Aws or Azure or Gcp or Oidc`

          - `Aws object`

            Asserting party: the AWS account the organization is bound to.

            - `type: optional "aws"`

              default: aws

            - `account_id: string`

            - `signed_principal: string`

              The AWS-signed ARN of the IAM principal that requested the token.

          - `Azure object`

            Asserting party: the Azure subscription the organization is bound to.

            - `type: optional "azure"`

              default: azure

            - `subscription_id: string`

          - `Gcp object`

            Asserting party: the GCP project the organization is bound to.

            - `type: optional "gcp"`

              default: gcp

            - `project_number: string`

          - `Oidc object`

            Asserting party: a customer-registered OIDC federation issuer.

            - `type: optional "oidc"`

              default: oidc

            - `issuer: optional string or null`

              The federation issuer's URL. Null when the presented credential failed verification.

        - `ip_address: optional string or null`

        - `subject: optional string or null`

          The provider's verified identifier for the caller; its form depends on the provider.

        - `user_agent: optional string or null`

      - `AttestedDeviceActor object`

        An attested mobile device authenticated via Apple App Attest.

        - `type: optional "attested_device_actor"`

          default: attested_device_actor

        - `external_client_id: string`

        - `kid_hash: string`

        - `ip_address: optional string or null`

        - `user_agent: optional string or null`

    - `deployment_id: string`

      The agent deployment that was deleted, e.g. "depl_01HX...".

    - `id: optional string`

      Unique identifier for the activity e.g. 'activity_abcd1234'

    - `created_at: optional string`

      When this activity occurred.

      format: date-time

    - `organization_id: optional string or null`

      Organization ID this activity is associated with

    - `organization_uuid: optional string or null`

      Organization UUID where the activity occurred. Null when the activity is not tied to an organization (for example, login and logout events or calls to the Compliance API).

    - `workspace_id: optional string or null`

      Tagged workspace ID, e.g. "wrkspc_01HX...". Optional because org-scoped credentials may not resolve a workspace at request time.

  - `PlatformAgentDeploymentPaused object`

    An agent deployment was paused on the API platform.

    - `type: optional "platform_agent_deployment_paused"`

      default: platform_agent_deployment_paused

    - `actor: APIActor or UserActor or UnauthenticatedUserActor or 9 more`

      - `APIActor object`

        - `type: optional "api_actor"`

          default: api_actor

        - `api_key_id: string`

        - `ip_address: string`

        - `user_agent: string`

      - `UserActor object`

        - `type: optional "user_actor"`

          default: user_actor

        - `email_address: string`

          format: email

        - `ip_address: string`

        - `user_agent: string`

        - `user_id: string`

      - `UnauthenticatedUserActor object`

        - `type: optional "unauthenticated_user_actor"`

          default: unauthenticated_user_actor

        - `ip_address: string`

        - `user_agent: string`

        - `unauthenticated_email_address: optional string or null`

          format: email

      - `AnthropicActor object`

        - `type: optional "anthropic_actor"`

          default: anthropic_actor

        - `email_address: optional string or null`

          format: email

      - `SystemActor object`

        Automated background processing performed by Anthropic systems, acting
        without a user or customer credential.

        - `type: optional "system_actor"`

          default: system_actor

        - `service: optional string or null`

          Name of the automated process that performed the action, when known.

      - `AgentActor object`

        An agent acting under its own identity rather than a user's.

        - `type: optional "agent_actor"`

          default: agent_actor

        - `agent_id: string`

          The agent's ID, such as "cagt_01HX...".

      - `AdminAPIKeyActor object`

        - `type: optional "admin_api_key_actor"`

          default: admin_api_key_actor

        - `admin_api_key_id: string`

        - `ip_address: string`

        - `user_agent: string`

      - `ServiceAccountActor object`

        - `type: optional "service_account_actor"`

          default: service_account_actor

        - `ip_address: string`

        - `service_account_id: string`

        - `user_agent: string`

      - `ScimDirectorySyncActor object`

        - `type: optional "scim_directory_sync_actor"`

          default: scim_directory_sync_actor

        - `directory_id: string`

        - `workos_event_id: string`

        - `idp_connection_type: optional string or null`

      - `FederatedIdentityActor object`

        A federated external workload authenticated via a verified OIDC token.

        Carries the verified issuer, subject, and audience claims from the
        presented JWT.

        - `type: optional "federated_identity_actor"`

          default: federated_identity_actor

        - `issuer: string`

        - `subject: string`

        - `audience: optional array of string`

        - `ip_address: optional string or null`

        - `user_agent: optional string or null`

      - `FederatedActor object`

        An external identity asserted by a trusted provider — a cloud-provider
        gateway or a customer-registered federation issuer — acting without an
        Anthropic-provisioned account or service account.

        - `type: optional "federated_actor"`

          default: federated_actor

        - `provider: Aws or Azure or Gcp or Oidc`

          - `Aws object`

            Asserting party: the AWS account the organization is bound to.

            - `type: optional "aws"`

              default: aws

            - `account_id: string`

            - `signed_principal: string`

              The AWS-signed ARN of the IAM principal that requested the token.

          - `Azure object`

            Asserting party: the Azure subscription the organization is bound to.

            - `type: optional "azure"`

              default: azure

            - `subscription_id: string`

          - `Gcp object`

            Asserting party: the GCP project the organization is bound to.

            - `type: optional "gcp"`

              default: gcp

            - `project_number: string`

          - `Oidc object`

            Asserting party: a customer-registered OIDC federation issuer.

            - `type: optional "oidc"`

              default: oidc

            - `issuer: optional string or null`

              The federation issuer's URL. Null when the presented credential failed verification.

        - `ip_address: optional string or null`

        - `subject: optional string or null`

          The provider's verified identifier for the caller; its form depends on the provider.

        - `user_agent: optional string or null`

      - `AttestedDeviceActor object`

        An attested mobile device authenticated via Apple App Attest.

        - `type: optional "attested_device_actor"`

          default: attested_device_actor

        - `external_client_id: string`

        - `kid_hash: string`

        - `ip_address: optional string or null`

        - `user_agent: optional string or null`

    - `deployment_id: string`

      The agent deployment that was paused, e.g. "depl_01HX...".

    - `id: optional string`

      Unique identifier for the activity e.g. 'activity_abcd1234'

    - `created_at: optional string`

      When this activity occurred.

      format: date-time

    - `organization_id: optional string or null`

      Organization ID this activity is associated with

    - `organization_uuid: optional string or null`

      Organization UUID where the activity occurred. Null when the activity is not tied to an organization (for example, login and logout events or calls to the Compliance API).

    - `workspace_id: optional string or null`

      Tagged workspace ID, e.g. "wrkspc_01HX...". Optional because org-scoped credentials may not resolve a workspace at request time.

  - `PlatformAgentDeploymentRunTriggered object`

    An agent deployment was run on demand on the API platform.

    - `type: optional "platform_agent_deployment_run_triggered"`

      default: platform_agent_deployment_run_triggered

    - `actor: APIActor or UserActor or UnauthenticatedUserActor or 9 more`

      - `APIActor object`

        - `type: optional "api_actor"`

          default: api_actor

        - `api_key_id: string`

        - `ip_address: string`

        - `user_agent: string`

      - `UserActor object`

        - `type: optional "user_actor"`

          default: user_actor

        - `email_address: string`

          format: email

        - `ip_address: string`

        - `user_agent: string`

        - `user_id: string`

      - `UnauthenticatedUserActor object`

        - `type: optional "unauthenticated_user_actor"`

          default: unauthenticated_user_actor

        - `ip_address: string`

        - `user_agent: string`

        - `unauthenticated_email_address: optional string or null`

          format: email

      - `AnthropicActor object`

        - `type: optional "anthropic_actor"`

          default: anthropic_actor

        - `email_address: optional string or null`

          format: email

      - `SystemActor object`

        Automated background processing performed by Anthropic systems, acting
        without a user or customer credential.

        - `type: optional "system_actor"`

          default: system_actor

        - `service: optional string or null`

          Name of the automated process that performed the action, when known.

      - `AgentActor object`

        An agent acting under its own identity rather than a user's.

        - `type: optional "agent_actor"`

          default: agent_actor

        - `agent_id: string`

          The agent's ID, such as "cagt_01HX...".

      - `AdminAPIKeyActor object`

        - `type: optional "admin_api_key_actor"`

          default: admin_api_key_actor

        - `admin_api_key_id: string`

        - `ip_address: string`

        - `user_agent: string`

      - `ServiceAccountActor object`

        - `type: optional "service_account_actor"`

          default: service_account_actor

        - `ip_address: string`

        - `service_account_id: string`

        - `user_agent: string`

      - `ScimDirectorySyncActor object`

        - `type: optional "scim_directory_sync_actor"`

          default: scim_directory_sync_actor

        - `directory_id: string`

        - `workos_event_id: string`

        - `idp_connection_type: optional string or null`

      - `FederatedIdentityActor object`

        A federated external workload authenticated via a verified OIDC token.

        Carries the verified issuer, subject, and audience claims from the
        presented JWT.

        - `type: optional "federated_identity_actor"`

          default: federated_identity_actor

        - `issuer: string`

        - `subject: string`

        - `audience: optional array of string`

        - `ip_address: optional string or null`

        - `user_agent: optional string or null`

      - `FederatedActor object`

        An external identity asserted by a trusted provider — a cloud-provider
        gateway or a customer-registered federation issuer — acting without an
        Anthropic-provisioned account or service account.

        - `type: optional "federated_actor"`

          default: federated_actor

        - `provider: Aws or Azure or Gcp or Oidc`

          - `Aws object`

            Asserting party: the AWS account the organization is bound to.

            - `type: optional "aws"`

              default: aws

            - `account_id: string`

            - `signed_principal: string`

              The AWS-signed ARN of the IAM principal that requested the token.

          - `Azure object`

            Asserting party: the Azure subscription the organization is bound to.

            - `type: optional "azure"`

              default: azure

            - `subscription_id: string`

          - `Gcp object`

            Asserting party: the GCP project the organization is bound to.

            - `type: optional "gcp"`

              default: gcp

            - `project_number: string`

          - `Oidc object`

            Asserting party: a customer-registered OIDC federation issuer.

            - `type: optional "oidc"`

              default: oidc

            - `issuer: optional string or null`

              The federation issuer's URL. Null when the presented credential failed verification.

        - `ip_address: optional string or null`

        - `subject: optional string or null`

          The provider's verified identifier for the caller; its form depends on the provider.

        - `user_agent: optional string or null`

      - `AttestedDeviceActor object`

        An attested mobile device authenticated via Apple App Attest.

        - `type: optional "attested_device_actor"`

          default: attested_device_actor

        - `external_client_id: string`

        - `kid_hash: string`

        - `ip_address: optional string or null`

        - `user_agent: optional string or null`

    - `deployment_id: string`

      The agent deployment that was run, e.g. "depl_01HX...".

    - `id: optional string`

      Unique identifier for the activity e.g. 'activity_abcd1234'

    - `created_at: optional string`

      When this activity occurred.

      format: date-time

    - `organization_id: optional string or null`

      Organization ID this activity is associated with

    - `organization_uuid: optional string or null`

      Organization UUID where the activity occurred. Null when the activity is not tied to an organization (for example, login and logout events or calls to the Compliance API).

    - `workspace_id: optional string or null`

      Tagged workspace ID, e.g. "wrkspc_01HX...". Optional because org-scoped credentials may not resolve a workspace at request time.

  - `PlatformAgentDeploymentUnpaused object`

    An agent deployment was resumed on the API platform.

    - `type: optional "platform_agent_deployment_unpaused"`

      default: platform_agent_deployment_unpaused

    - `actor: APIActor or UserActor or UnauthenticatedUserActor or 9 more`

      - `APIActor object`

        - `type: optional "api_actor"`

          default: api_actor

        - `api_key_id: string`

        - `ip_address: string`

        - `user_agent: string`

      - `UserActor object`

        - `type: optional "user_actor"`

          default: user_actor

        - `email_address: string`

          format: email

        - `ip_address: string`

        - `user_agent: string`

        - `user_id: string`

      - `UnauthenticatedUserActor object`

        - `type: optional "unauthenticated_user_actor"`

          default: unauthenticated_user_actor

        - `ip_address: string`

        - `user_agent: string`

        - `unauthenticated_email_address: optional string or null`

          format: email

      - `AnthropicActor object`

        - `type: optional "anthropic_actor"`

          default: anthropic_actor

        - `email_address: optional string or null`

          format: email

      - `SystemActor object`

        Automated background processing performed by Anthropic systems, acting
        without a user or customer credential.

        - `type: optional "system_actor"`

          default: system_actor

        - `service: optional string or null`

          Name of the automated process that performed the action, when known.

      - `AgentActor object`

        An agent acting under its own identity rather than a user's.

        - `type: optional "agent_actor"`

          default: agent_actor

        - `agent_id: string`

          The agent's ID, such as "cagt_01HX...".

      - `AdminAPIKeyActor object`

        - `type: optional "admin_api_key_actor"`

          default: admin_api_key_actor

        - `admin_api_key_id: string`

        - `ip_address: string`

        - `user_agent: string`

      - `ServiceAccountActor object`

        - `type: optional "service_account_actor"`

          default: service_account_actor

        - `ip_address: string`

        - `service_account_id: string`

        - `user_agent: string`

      - `ScimDirectorySyncActor object`

        - `type: optional "scim_directory_sync_actor"`

          default: scim_directory_sync_actor

        - `directory_id: string`

        - `workos_event_id: string`

        - `idp_connection_type: optional string or null`

      - `FederatedIdentityActor object`

        A federated external workload authenticated via a verified OIDC token.

        Carries the verified issuer, subject, and audience claims from the
        presented JWT.

        - `type: optional "federated_identity_actor"`

          default: federated_identity_actor

        - `issuer: string`

        - `subject: string`

        - `audience: optional array of string`

        - `ip_address: optional string or null`

        - `user_agent: optional string or null`

      - `FederatedActor object`

        An external identity asserted by a trusted provider — a cloud-provider
        gateway or a customer-registered federation issuer — acting without an
        Anthropic-provisioned account or service account.

        - `type: optional "federated_actor"`

          default: federated_actor

        - `provider: Aws or Azure or Gcp or Oidc`

          - `Aws object`

            Asserting party: the AWS account the organization is bound to.

            - `type: optional "aws"`

              default: aws

            - `account_id: string`

            - `signed_principal: string`

              The AWS-signed ARN of the IAM principal that requested the token.

          - `Azure object`

            Asserting party: the Azure subscription the organization is bound to.

            - `type: optional "azure"`

              default: azure

            - `subscription_id: string`

          - `Gcp object`

            Asserting party: the GCP project the organization is bound to.

            - `type: optional "gcp"`

              default: gcp

            - `project_number: string`

          - `Oidc object`

            Asserting party: a customer-registered OIDC federation issuer.

            - `type: optional "oidc"`

              default: oidc

            - `issuer: optional string or null`

              The federation issuer's URL. Null when the presented credential failed verification.

        - `ip_address: optional string or null`

        - `subject: optional string or null`

          The provider's verified identifier for the caller; its form depends on the provider.

        - `user_agent: optional string or null`

      - `AttestedDeviceActor object`

        An attested mobile device authenticated via Apple App Attest.

        - `type: optional "attested_device_actor"`

          default: attested_device_actor

        - `external_client_id: string`

        - `kid_hash: string`

        - `ip_address: optional string or null`

        - `user_agent: optional string or null`

    - `deployment_id: string`

      The agent deployment that was resumed, e.g. "depl_01HX...".

    - `id: optional string`

      Unique identifier for the activity e.g. 'activity_abcd1234'

    - `created_at: optional string`

      When this activity occurred.

      format: date-time

    - `organization_id: optional string or null`

      Organization ID this activity is associated with

    - `organization_uuid: optional string or null`

      Organization UUID where the activity occurred. Null when the activity is not tied to an organization (for example, login and logout events or calls to the Compliance API).

    - `workspace_id: optional string or null`

      Tagged workspace ID, e.g. "wrkspc_01HX...". Optional because org-scoped credentials may not resolve a workspace at request time.

  - `PlatformAgentDeploymentUpdated object`

    An agent deployment was updated on the API platform.

    - `type: optional "platform_agent_deployment_updated"`

      default: platform_agent_deployment_updated

    - `actor: APIActor or UserActor or UnauthenticatedUserActor or 9 more`

      - `APIActor object`

        - `type: optional "api_actor"`

          default: api_actor

        - `api_key_id: string`

        - `ip_address: string`

        - `user_agent: string`

      - `UserActor object`

        - `type: optional "user_actor"`

          default: user_actor

        - `email_address: string`

          format: email

        - `ip_address: string`

        - `user_agent: string`

        - `user_id: string`

      - `UnauthenticatedUserActor object`

        - `type: optional "unauthenticated_user_actor"`

          default: unauthenticated_user_actor

        - `ip_address: string`

        - `user_agent: string`

        - `unauthenticated_email_address: optional string or null`

          format: email

      - `AnthropicActor object`

        - `type: optional "anthropic_actor"`

          default: anthropic_actor

        - `email_address: optional string or null`

          format: email

      - `SystemActor object`

        Automated background processing performed by Anthropic systems, acting
        without a user or customer credential.

        - `type: optional "system_actor"`

          default: system_actor

        - `service: optional string or null`

          Name of the automated process that performed the action, when known.

      - `AgentActor object`

        An agent acting under its own identity rather than a user's.

        - `type: optional "agent_actor"`

          default: agent_actor

        - `agent_id: string`

          The agent's ID, such as "cagt_01HX...".

      - `AdminAPIKeyActor object`

        - `type: optional "admin_api_key_actor"`

          default: admin_api_key_actor

        - `admin_api_key_id: string`

        - `ip_address: string`

        - `user_agent: string`

      - `ServiceAccountActor object`

        - `type: optional "service_account_actor"`

          default: service_account_actor

        - `ip_address: string`

        - `service_account_id: string`

        - `user_agent: string`

      - `ScimDirectorySyncActor object`

        - `type: optional "scim_directory_sync_actor"`

          default: scim_directory_sync_actor

        - `directory_id: string`

        - `workos_event_id: string`

        - `idp_connection_type: optional string or null`

      - `FederatedIdentityActor object`

        A federated external workload authenticated via a verified OIDC token.

        Carries the verified issuer, subject, and audience claims from the
        presented JWT.

        - `type: optional "federated_identity_actor"`

          default: federated_identity_actor

        - `issuer: string`

        - `subject: string`

        - `audience: optional array of string`

        - `ip_address: optional string or null`

        - `user_agent: optional string or null`

      - `FederatedActor object`

        An external identity asserted by a trusted provider — a cloud-provider
        gateway or a customer-registered federation issuer — acting without an
        Anthropic-provisioned account or service account.

        - `type: optional "federated_actor"`

          default: federated_actor

        - `provider: Aws or Azure or Gcp or Oidc`

          - `Aws object`

            Asserting party: the AWS account the organization is bound to.

            - `type: optional "aws"`

              default: aws

            - `account_id: string`

            - `signed_principal: string`

              The AWS-signed ARN of the IAM principal that requested the token.

          - `Azure object`

            Asserting party: the Azure subscription the organization is bound to.

            - `type: optional "azure"`

              default: azure

            - `subscription_id: string`

          - `Gcp object`

            Asserting party: the GCP project the organization is bound to.

            - `type: optional "gcp"`

              default: gcp

            - `project_number: string`

          - `Oidc object`

            Asserting party: a customer-registered OIDC federation issuer.

            - `type: optional "oidc"`

              default: oidc

            - `issuer: optional string or null`

              The federation issuer's URL. Null when the presented credential failed verification.

        - `ip_address: optional string or null`

        - `subject: optional string or null`

          The provider's verified identifier for the caller; its form depends on the provider.

        - `user_agent: optional string or null`

      - `AttestedDeviceActor object`

        An attested mobile device authenticated via Apple App Attest.

        - `type: optional "attested_device_actor"`

          default: attested_device_actor

        - `external_client_id: string`

        - `kid_hash: string`

        - `ip_address: optional string or null`

        - `user_agent: optional string or null`

    - `deployment_id: string`

      The agent deployment that was updated, e.g. "depl_01HX...".

    - `id: optional string`

      Unique identifier for the activity e.g. 'activity_abcd1234'

    - `created_at: optional string`

      When this activity occurred.

      format: date-time

    - `organization_id: optional string or null`

      Organization ID this activity is associated with

    - `organization_uuid: optional string or null`

      Organization UUID where the activity occurred. Null when the activity is not tied to an organization (for example, login and logout events or calls to the Compliance API).

    - `workspace_id: optional string or null`

      Tagged workspace ID, e.g. "wrkspc_01HX...". Optional because org-scoped credentials may not resolve a workspace at request time.

  - `PlatformAgentSessionArchived object`

    An agent session was archived on the API platform.

    - `type: optional "platform_agent_session_archived"`

      default: platform_agent_session_archived

    - `actor: APIActor or UserActor or UnauthenticatedUserActor or 9 more`

      - `APIActor object`

        - `type: optional "api_actor"`

          default: api_actor

        - `api_key_id: string`

        - `ip_address: string`

        - `user_agent: string`

      - `UserActor object`

        - `type: optional "user_actor"`

          default: user_actor

        - `email_address: string`

          format: email

        - `ip_address: string`

        - `user_agent: string`

        - `user_id: string`

      - `UnauthenticatedUserActor object`

        - `type: optional "unauthenticated_user_actor"`

          default: unauthenticated_user_actor

        - `ip_address: string`

        - `user_agent: string`

        - `unauthenticated_email_address: optional string or null`

          format: email

      - `AnthropicActor object`

        - `type: optional "anthropic_actor"`

          default: anthropic_actor

        - `email_address: optional string or null`

          format: email

      - `SystemActor object`

        Automated background processing performed by Anthropic systems, acting
        without a user or customer credential.

        - `type: optional "system_actor"`

          default: system_actor

        - `service: optional string or null`

          Name of the automated process that performed the action, when known.

      - `AgentActor object`

        An agent acting under its own identity rather than a user's.

        - `type: optional "agent_actor"`

          default: agent_actor

        - `agent_id: string`

          The agent's ID, such as "cagt_01HX...".

      - `AdminAPIKeyActor object`

        - `type: optional "admin_api_key_actor"`

          default: admin_api_key_actor

        - `admin_api_key_id: string`

        - `ip_address: string`

        - `user_agent: string`

      - `ServiceAccountActor object`

        - `type: optional "service_account_actor"`

          default: service_account_actor

        - `ip_address: string`

        - `service_account_id: string`

        - `user_agent: string`

      - `ScimDirectorySyncActor object`

        - `type: optional "scim_directory_sync_actor"`

          default: scim_directory_sync_actor

        - `directory_id: string`

        - `workos_event_id: string`

        - `idp_connection_type: optional string or null`

      - `FederatedIdentityActor object`

        A federated external workload authenticated via a verified OIDC token.

        Carries the verified issuer, subject, and audience claims from the
        presented JWT.

        - `type: optional "federated_identity_actor"`

          default: federated_identity_actor

        - `issuer: string`

        - `subject: string`

        - `audience: optional array of string`

        - `ip_address: optional string or null`

        - `user_agent: optional string or null`

      - `FederatedActor object`

        An external identity asserted by a trusted provider — a cloud-provider
        gateway or a customer-registered federation issuer — acting without an
        Anthropic-provisioned account or service account.

        - `type: optional "federated_actor"`

          default: federated_actor

        - `provider: Aws or Azure or Gcp or Oidc`

          - `Aws object`

            Asserting party: the AWS account the organization is bound to.

            - `type: optional "aws"`

              default: aws

            - `account_id: string`

            - `signed_principal: string`

              The AWS-signed ARN of the IAM principal that requested the token.

          - `Azure object`

            Asserting party: the Azure subscription the organization is bound to.

            - `type: optional "azure"`

              default: azure

            - `subscription_id: string`

          - `Gcp object`

            Asserting party: the GCP project the organization is bound to.

            - `type: optional "gcp"`

              default: gcp

            - `project_number: string`

          - `Oidc object`

            Asserting party: a customer-registered OIDC federation issuer.

            - `type: optional "oidc"`

              default: oidc

            - `issuer: optional string or null`

              The federation issuer's URL. Null when the presented credential failed verification.

        - `ip_address: optional string or null`

        - `subject: optional string or null`

          The provider's verified identifier for the caller; its form depends on the provider.

        - `user_agent: optional string or null`

      - `AttestedDeviceActor object`

        An attested mobile device authenticated via Apple App Attest.

        - `type: optional "attested_device_actor"`

          default: attested_device_actor

        - `external_client_id: string`

        - `kid_hash: string`

        - `ip_address: optional string or null`

        - `user_agent: optional string or null`

    - `session_id: string`

      The agent session that was archived, e.g. "session_01HX...".

    - `id: optional string`

      Unique identifier for the activity e.g. 'activity_abcd1234'

    - `created_at: optional string`

      When this activity occurred.

      format: date-time

    - `organization_id: optional string or null`

      Organization ID this activity is associated with

    - `organization_uuid: optional string or null`

      Organization UUID where the activity occurred. Null when the activity is not tied to an organization (for example, login and logout events or calls to the Compliance API).

    - `workspace_id: optional string or null`

      Tagged workspace ID, e.g. "wrkspc_01HX...". Optional because org-scoped credentials may not resolve a workspace at request time.

  - `PlatformAgentSessionCreated object`

    An agent session was created on the API platform.

    - `type: optional "platform_agent_session_created"`

      default: platform_agent_session_created

    - `actor: APIActor or UserActor or UnauthenticatedUserActor or 9 more`

      - `APIActor object`

        - `type: optional "api_actor"`

          default: api_actor

        - `api_key_id: string`

        - `ip_address: string`

        - `user_agent: string`

      - `UserActor object`

        - `type: optional "user_actor"`

          default: user_actor

        - `email_address: string`

          format: email

        - `ip_address: string`

        - `user_agent: string`

        - `user_id: string`

      - `UnauthenticatedUserActor object`

        - `type: optional "unauthenticated_user_actor"`

          default: unauthenticated_user_actor

        - `ip_address: string`

        - `user_agent: string`

        - `unauthenticated_email_address: optional string or null`

          format: email

      - `AnthropicActor object`

        - `type: optional "anthropic_actor"`

          default: anthropic_actor

        - `email_address: optional string or null`

          format: email

      - `SystemActor object`

        Automated background processing performed by Anthropic systems, acting
        without a user or customer credential.

        - `type: optional "system_actor"`

          default: system_actor

        - `service: optional string or null`

          Name of the automated process that performed the action, when known.

      - `AgentActor object`

        An agent acting under its own identity rather than a user's.

        - `type: optional "agent_actor"`

          default: agent_actor

        - `agent_id: string`

          The agent's ID, such as "cagt_01HX...".

      - `AdminAPIKeyActor object`

        - `type: optional "admin_api_key_actor"`

          default: admin_api_key_actor

        - `admin_api_key_id: string`

        - `ip_address: string`

        - `user_agent: string`

      - `ServiceAccountActor object`

        - `type: optional "service_account_actor"`

          default: service_account_actor

        - `ip_address: string`

        - `service_account_id: string`

        - `user_agent: string`

      - `ScimDirectorySyncActor object`

        - `type: optional "scim_directory_sync_actor"`

          default: scim_directory_sync_actor

        - `directory_id: string`

        - `workos_event_id: string`

        - `idp_connection_type: optional string or null`

      - `FederatedIdentityActor object`

        A federated external workload authenticated via a verified OIDC token.

        Carries the verified issuer, subject, and audience claims from the
        presented JWT.

        - `type: optional "federated_identity_actor"`

          default: federated_identity_actor

        - `issuer: string`

        - `subject: string`

        - `audience: optional array of string`

        - `ip_address: optional string or null`

        - `user_agent: optional string or null`

      - `FederatedActor object`

        An external identity asserted by a trusted provider — a cloud-provider
        gateway or a customer-registered federation issuer — acting without an
        Anthropic-provisioned account or service account.

        - `type: optional "federated_actor"`

          default: federated_actor

        - `provider: Aws or Azure or Gcp or Oidc`

          - `Aws object`

            Asserting party: the AWS account the organization is bound to.

            - `type: optional "aws"`

              default: aws

            - `account_id: string`

            - `signed_principal: string`

              The AWS-signed ARN of the IAM principal that requested the token.

          - `Azure object`

            Asserting party: the Azure subscription the organization is bound to.

            - `type: optional "azure"`

              default: azure

            - `subscription_id: string`

          - `Gcp object`

            Asserting party: the GCP project the organization is bound to.

            - `type: optional "gcp"`

              default: gcp

            - `project_number: string`

          - `Oidc object`

            Asserting party: a customer-registered OIDC federation issuer.

            - `type: optional "oidc"`

              default: oidc

            - `issuer: optional string or null`

              The federation issuer's URL. Null when the presented credential failed verification.

        - `ip_address: optional string or null`

        - `subject: optional string or null`

          The provider's verified identifier for the caller; its form depends on the provider.

        - `user_agent: optional string or null`

      - `AttestedDeviceActor object`

        An attested mobile device authenticated via Apple App Attest.

        - `type: optional "attested_device_actor"`

          default: attested_device_actor

        - `external_client_id: string`

        - `kid_hash: string`

        - `ip_address: optional string or null`

        - `user_agent: optional string or null`

    - `session_id: string`

      The agent session that was created, e.g. "session_01HX...".

    - `id: optional string`

      Unique identifier for the activity e.g. 'activity_abcd1234'

    - `created_at: optional string`

      When this activity occurred.

      format: date-time

    - `organization_id: optional string or null`

      Organization ID this activity is associated with

    - `organization_uuid: optional string or null`

      Organization UUID where the activity occurred. Null when the activity is not tied to an organization (for example, login and logout events or calls to the Compliance API).

    - `workspace_id: optional string or null`

      Tagged workspace ID, e.g. "wrkspc_01HX...". Optional because org-scoped credentials may not resolve a workspace at request time.

  - `PlatformAgentSessionDeleted object`

    An agent session was deleted from the API platform.

    - `type: optional "platform_agent_session_deleted"`

      default: platform_agent_session_deleted

    - `actor: APIActor or UserActor or UnauthenticatedUserActor or 9 more`

      - `APIActor object`

        - `type: optional "api_actor"`

          default: api_actor

        - `api_key_id: string`

        - `ip_address: string`

        - `user_agent: string`

      - `UserActor object`

        - `type: optional "user_actor"`

          default: user_actor

        - `email_address: string`

          format: email

        - `ip_address: string`

        - `user_agent: string`

        - `user_id: string`

      - `UnauthenticatedUserActor object`

        - `type: optional "unauthenticated_user_actor"`

          default: unauthenticated_user_actor

        - `ip_address: string`

        - `user_agent: string`

        - `unauthenticated_email_address: optional string or null`

          format: email

      - `AnthropicActor object`

        - `type: optional "anthropic_actor"`

          default: anthropic_actor

        - `email_address: optional string or null`

          format: email

      - `SystemActor object`

        Automated background processing performed by Anthropic systems, acting
        without a user or customer credential.

        - `type: optional "system_actor"`

          default: system_actor

        - `service: optional string or null`

          Name of the automated process that performed the action, when known.

      - `AgentActor object`

        An agent acting under its own identity rather than a user's.

        - `type: optional "agent_actor"`

          default: agent_actor

        - `agent_id: string`

          The agent's ID, such as "cagt_01HX...".

      - `AdminAPIKeyActor object`

        - `type: optional "admin_api_key_actor"`

          default: admin_api_key_actor

        - `admin_api_key_id: string`

        - `ip_address: string`

        - `user_agent: string`

      - `ServiceAccountActor object`

        - `type: optional "service_account_actor"`

          default: service_account_actor

        - `ip_address: string`

        - `service_account_id: string`

        - `user_agent: string`

      - `ScimDirectorySyncActor object`

        - `type: optional "scim_directory_sync_actor"`

          default: scim_directory_sync_actor

        - `directory_id: string`

        - `workos_event_id: string`

        - `idp_connection_type: optional string or null`

      - `FederatedIdentityActor object`

        A federated external workload authenticated via a verified OIDC token.

        Carries the verified issuer, subject, and audience claims from the
        presented JWT.

        - `type: optional "federated_identity_actor"`

          default: federated_identity_actor

        - `issuer: string`

        - `subject: string`

        - `audience: optional array of string`

        - `ip_address: optional string or null`

        - `user_agent: optional string or null`

      - `FederatedActor object`

        An external identity asserted by a trusted provider — a cloud-provider
        gateway or a customer-registered federation issuer — acting without an
        Anthropic-provisioned account or service account.

        - `type: optional "federated_actor"`

          default: federated_actor

        - `provider: Aws or Azure or Gcp or Oidc`

          - `Aws object`

            Asserting party: the AWS account the organization is bound to.

            - `type: optional "aws"`

              default: aws

            - `account_id: string`

            - `signed_principal: string`

              The AWS-signed ARN of the IAM principal that requested the token.

          - `Azure object`

            Asserting party: the Azure subscription the organization is bound to.

            - `type: optional "azure"`

              default: azure

            - `subscription_id: string`

          - `Gcp object`

            Asserting party: the GCP project the organization is bound to.

            - `type: optional "gcp"`

              default: gcp

            - `project_number: string`

          - `Oidc object`

            Asserting party: a customer-registered OIDC federation issuer.

            - `type: optional "oidc"`

              default: oidc

            - `issuer: optional string or null`

              The federation issuer's URL. Null when the presented credential failed verification.

        - `ip_address: optional string or null`

        - `subject: optional string or null`

          The provider's verified identifier for the caller; its form depends on the provider.

        - `user_agent: optional string or null`

      - `AttestedDeviceActor object`

        An attested mobile device authenticated via Apple App Attest.

        - `type: optional "attested_device_actor"`

          default: attested_device_actor

        - `external_client_id: string`

        - `kid_hash: string`

        - `ip_address: optional string or null`

        - `user_agent: optional string or null`

    - `session_id: string`

      The agent session that was deleted, e.g. "session_01HX...".

    - `id: optional string`

      Unique identifier for the activity e.g. 'activity_abcd1234'

    - `created_at: optional string`

      When this activity occurred.

      format: date-time

    - `organization_id: optional string or null`

      Organization ID this activity is associated with

    - `organization_uuid: optional string or null`

      Organization UUID where the activity occurred. Null when the activity is not tied to an organization (for example, login and logout events or calls to the Compliance API).

    - `workspace_id: optional string or null`

      Tagged workspace ID, e.g. "wrkspc_01HX...". Optional because org-scoped credentials may not resolve a workspace at request time.

  - `PlatformAgentSessionResourceAdded object`

    A resource was attached to an agent session.

    - `type: optional "platform_agent_session_resource_added"`

      default: platform_agent_session_resource_added

    - `actor: APIActor or UserActor or UnauthenticatedUserActor or 9 more`

      - `APIActor object`

        - `type: optional "api_actor"`

          default: api_actor

        - `api_key_id: string`

        - `ip_address: string`

        - `user_agent: string`

      - `UserActor object`

        - `type: optional "user_actor"`

          default: user_actor

        - `email_address: string`

          format: email

        - `ip_address: string`

        - `user_agent: string`

        - `user_id: string`

      - `UnauthenticatedUserActor object`

        - `type: optional "unauthenticated_user_actor"`

          default: unauthenticated_user_actor

        - `ip_address: string`

        - `user_agent: string`

        - `unauthenticated_email_address: optional string or null`

          format: email

      - `AnthropicActor object`

        - `type: optional "anthropic_actor"`

          default: anthropic_actor

        - `email_address: optional string or null`

          format: email

      - `SystemActor object`

        Automated background processing performed by Anthropic systems, acting
        without a user or customer credential.

        - `type: optional "system_actor"`

          default: system_actor

        - `service: optional string or null`

          Name of the automated process that performed the action, when known.

      - `AgentActor object`

        An agent acting under its own identity rather than a user's.

        - `type: optional "agent_actor"`

          default: agent_actor

        - `agent_id: string`

          The agent's ID, such as "cagt_01HX...".

      - `AdminAPIKeyActor object`

        - `type: optional "admin_api_key_actor"`

          default: admin_api_key_actor

        - `admin_api_key_id: string`

        - `ip_address: string`

        - `user_agent: string`

      - `ServiceAccountActor object`

        - `type: optional "service_account_actor"`

          default: service_account_actor

        - `ip_address: string`

        - `service_account_id: string`

        - `user_agent: string`

      - `ScimDirectorySyncActor object`

        - `type: optional "scim_directory_sync_actor"`

          default: scim_directory_sync_actor

        - `directory_id: string`

        - `workos_event_id: string`

        - `idp_connection_type: optional string or null`

      - `FederatedIdentityActor object`

        A federated external workload authenticated via a verified OIDC token.

        Carries the verified issuer, subject, and audience claims from the
        presented JWT.

        - `type: optional "federated_identity_actor"`

          default: federated_identity_actor

        - `issuer: string`

        - `subject: string`

        - `audience: optional array of string`

        - `ip_address: optional string or null`

        - `user_agent: optional string or null`

      - `FederatedActor object`

        An external identity asserted by a trusted provider — a cloud-provider
        gateway or a customer-registered federation issuer — acting without an
        Anthropic-provisioned account or service account.

        - `type: optional "federated_actor"`

          default: federated_actor

        - `provider: Aws or Azure or Gcp or Oidc`

          - `Aws object`

            Asserting party: the AWS account the organization is bound to.

            - `type: optional "aws"`

              default: aws

            - `account_id: string`

            - `signed_principal: string`

              The AWS-signed ARN of the IAM principal that requested the token.

          - `Azure object`

            Asserting party: the Azure subscription the organization is bound to.

            - `type: optional "azure"`

              default: azure

            - `subscription_id: string`

          - `Gcp object`

            Asserting party: the GCP project the organization is bound to.

            - `type: optional "gcp"`

              default: gcp

            - `project_number: string`

          - `Oidc object`

            Asserting party: a customer-registered OIDC federation issuer.

            - `type: optional "oidc"`

              default: oidc

            - `issuer: optional string or null`

              The federation issuer's URL. Null when the presented credential failed verification.

        - `ip_address: optional string or null`

        - `subject: optional string or null`

          The provider's verified identifier for the caller; its form depends on the provider.

        - `user_agent: optional string or null`

      - `AttestedDeviceActor object`

        An attested mobile device authenticated via Apple App Attest.

        - `type: optional "attested_device_actor"`

          default: attested_device_actor

        - `external_client_id: string`

        - `kid_hash: string`

        - `ip_address: optional string or null`

        - `user_agent: optional string or null`

    - `resource_id: string`

      The resource that was attached, e.g. "resource_01HX...".

    - `session_id: string`

      The agent session the resource was attached to, e.g. "session_01HX...".

    - `id: optional string`

      Unique identifier for the activity e.g. 'activity_abcd1234'

    - `created_at: optional string`

      When this activity occurred.

      format: date-time

    - `organization_id: optional string or null`

      Organization ID this activity is associated with

    - `organization_uuid: optional string or null`

      Organization UUID where the activity occurred. Null when the activity is not tied to an organization (for example, login and logout events or calls to the Compliance API).

    - `workspace_id: optional string or null`

      Tagged workspace ID, e.g. "wrkspc_01HX...". Optional because org-scoped credentials may not resolve a workspace at request time.

  - `PlatformAgentSessionResourceDeleted object`

    A resource attached to an agent session was removed.

    - `type: optional "platform_agent_session_resource_deleted"`

      default: platform_agent_session_resource_deleted

    - `actor: APIActor or UserActor or UnauthenticatedUserActor or 9 more`

      - `APIActor object`

        - `type: optional "api_actor"`

          default: api_actor

        - `api_key_id: string`

        - `ip_address: string`

        - `user_agent: string`

      - `UserActor object`

        - `type: optional "user_actor"`

          default: user_actor

        - `email_address: string`

          format: email

        - `ip_address: string`

        - `user_agent: string`

        - `user_id: string`

      - `UnauthenticatedUserActor object`

        - `type: optional "unauthenticated_user_actor"`

          default: unauthenticated_user_actor

        - `ip_address: string`

        - `user_agent: string`

        - `unauthenticated_email_address: optional string or null`

          format: email

      - `AnthropicActor object`

        - `type: optional "anthropic_actor"`

          default: anthropic_actor

        - `email_address: optional string or null`

          format: email

      - `SystemActor object`

        Automated background processing performed by Anthropic systems, acting
        without a user or customer credential.

        - `type: optional "system_actor"`

          default: system_actor

        - `service: optional string or null`

          Name of the automated process that performed the action, when known.

      - `AgentActor object`

        An agent acting under its own identity rather than a user's.

        - `type: optional "agent_actor"`

          default: agent_actor

        - `agent_id: string`

          The agent's ID, such as "cagt_01HX...".

      - `AdminAPIKeyActor object`

        - `type: optional "admin_api_key_actor"`

          default: admin_api_key_actor

        - `admin_api_key_id: string`

        - `ip_address: string`

        - `user_agent: string`

      - `ServiceAccountActor object`

        - `type: optional "service_account_actor"`

          default: service_account_actor

        - `ip_address: string`

        - `service_account_id: string`

        - `user_agent: string`

      - `ScimDirectorySyncActor object`

        - `type: optional "scim_directory_sync_actor"`

          default: scim_directory_sync_actor

        - `directory_id: string`

        - `workos_event_id: string`

        - `idp_connection_type: optional string or null`

      - `FederatedIdentityActor object`

        A federated external workload authenticated via a verified OIDC token.

        Carries the verified issuer, subject, and audience claims from the
        presented JWT.

        - `type: optional "federated_identity_actor"`

          default: federated_identity_actor

        - `issuer: string`

        - `subject: string`

        - `audience: optional array of string`

        - `ip_address: optional string or null`

        - `user_agent: optional string or null`

      - `FederatedActor object`

        An external identity asserted by a trusted provider — a cloud-provider
        gateway or a customer-registered federation issuer — acting without an
        Anthropic-provisioned account or service account.

        - `type: optional "federated_actor"`

          default: federated_actor

        - `provider: Aws or Azure or Gcp or Oidc`

          - `Aws object`

            Asserting party: the AWS account the organization is bound to.

            - `type: optional "aws"`

              default: aws

            - `account_id: string`

            - `signed_principal: string`

              The AWS-signed ARN of the IAM principal that requested the token.

          - `Azure object`

            Asserting party: the Azure subscription the organization is bound to.

            - `type: optional "azure"`

              default: azure

            - `subscription_id: string`

          - `Gcp object`

            Asserting party: the GCP project the organization is bound to.

            - `type: optional "gcp"`

              default: gcp

            - `project_number: string`

          - `Oidc object`

            Asserting party: a customer-registered OIDC federation issuer.

            - `type: optional "oidc"`

              default: oidc

            - `issuer: optional string or null`

              The federation issuer's URL. Null when the presented credential failed verification.

        - `ip_address: optional string or null`

        - `subject: optional string or null`

          The provider's verified identifier for the caller; its form depends on the provider.

        - `user_agent: optional string or null`

      - `AttestedDeviceActor object`

        An attested mobile device authenticated via Apple App Attest.

        - `type: optional "attested_device_actor"`

          default: attested_device_actor

        - `external_client_id: string`

        - `kid_hash: string`

        - `ip_address: optional string or null`

        - `user_agent: optional string or null`

    - `resource_id: string`

      The resource that was removed, e.g. "resource_01HX...".

    - `session_id: string`

      The agent session the resource belonged to, e.g. "session_01HX...".

    - `id: optional string`

      Unique identifier for the activity e.g. 'activity_abcd1234'

    - `created_at: optional string`

      When this activity occurred.

      format: date-time

    - `organization_id: optional string or null`

      Organization ID this activity is associated with

    - `organization_uuid: optional string or null`

      Organization UUID where the activity occurred. Null when the activity is not tied to an organization (for example, login and logout events or calls to the Compliance API).

    - `workspace_id: optional string or null`

      Tagged workspace ID, e.g. "wrkspc_01HX...". Optional because org-scoped credentials may not resolve a workspace at request time.

  - `PlatformAgentSessionResourceUpdated object`

    A resource attached to an agent session was updated.

    - `type: optional "platform_agent_session_resource_updated"`

      default: platform_agent_session_resource_updated

    - `actor: APIActor or UserActor or UnauthenticatedUserActor or 9 more`

      - `APIActor object`

        - `type: optional "api_actor"`

          default: api_actor

        - `api_key_id: string`

        - `ip_address: string`

        - `user_agent: string`

      - `UserActor object`

        - `type: optional "user_actor"`

          default: user_actor

        - `email_address: string`

          format: email

        - `ip_address: string`

        - `user_agent: string`

        - `user_id: string`

      - `UnauthenticatedUserActor object`

        - `type: optional "unauthenticated_user_actor"`

          default: unauthenticated_user_actor

        - `ip_address: string`

        - `user_agent: string`

        - `unauthenticated_email_address: optional string or null`

          format: email

      - `AnthropicActor object`

        - `type: optional "anthropic_actor"`

          default: anthropic_actor

        - `email_address: optional string or null`

          format: email

      - `SystemActor object`

        Automated background processing performed by Anthropic systems, acting
        without a user or customer credential.

        - `type: optional "system_actor"`

          default: system_actor

        - `service: optional string or null`

          Name of the automated process that performed the action, when known.

      - `AgentActor object`

        An agent acting under its own identity rather than a user's.

        - `type: optional "agent_actor"`

          default: agent_actor

        - `agent_id: string`

          The agent's ID, such as "cagt_01HX...".

      - `AdminAPIKeyActor object`

        - `type: optional "admin_api_key_actor"`

          default: admin_api_key_actor

        - `admin_api_key_id: string`

        - `ip_address: string`

        - `user_agent: string`

      - `ServiceAccountActor object`

        - `type: optional "service_account_actor"`

          default: service_account_actor

        - `ip_address: string`

        - `service_account_id: string`

        - `user_agent: string`

      - `ScimDirectorySyncActor object`

        - `type: optional "scim_directory_sync_actor"`

          default: scim_directory_sync_actor

        - `directory_id: string`

        - `workos_event_id: string`

        - `idp_connection_type: optional string or null`

      - `FederatedIdentityActor object`

        A federated external workload authenticated via a verified OIDC token.

        Carries the verified issuer, subject, and audience claims from the
        presented JWT.

        - `type: optional "federated_identity_actor"`

          default: federated_identity_actor

        - `issuer: string`

        - `subject: string`

        - `audience: optional array of string`

        - `ip_address: optional string or null`

        - `user_agent: optional string or null`

      - `FederatedActor object`

        An external identity asserted by a trusted provider — a cloud-provider
        gateway or a customer-registered federation issuer — acting without an
        Anthropic-provisioned account or service account.

        - `type: optional "federated_actor"`

          default: federated_actor

        - `provider: Aws or Azure or Gcp or Oidc`

          - `Aws object`

            Asserting party: the AWS account the organization is bound to.

            - `type: optional "aws"`

              default: aws

            - `account_id: string`

            - `signed_principal: string`

              The AWS-signed ARN of the IAM principal that requested the token.

          - `Azure object`

            Asserting party: the Azure subscription the organization is bound to.

            - `type: optional "azure"`

              default: azure

            - `subscription_id: string`

          - `Gcp object`

            Asserting party: the GCP project the organization is bound to.

            - `type: optional "gcp"`

              default: gcp

            - `project_number: string`

          - `Oidc object`

            Asserting party: a customer-registered OIDC federation issuer.

            - `type: optional "oidc"`

              default: oidc

            - `issuer: optional string or null`

              The federation issuer's URL. Null when the presented credential failed verification.

        - `ip_address: optional string or null`

        - `subject: optional string or null`

          The provider's verified identifier for the caller; its form depends on the provider.

        - `user_agent: optional string or null`

      - `AttestedDeviceActor object`

        An attested mobile device authenticated via Apple App Attest.

        - `type: optional "attested_device_actor"`

          default: attested_device_actor

        - `external_client_id: string`

        - `kid_hash: string`

        - `ip_address: optional string or null`

        - `user_agent: optional string or null`

    - `resource_id: string`

      The resource that was updated, e.g. "resource_01HX...".

    - `session_id: string`

      The agent session the resource belongs to, e.g. "session_01HX...".

    - `id: optional string`

      Unique identifier for the activity e.g. 'activity_abcd1234'

    - `created_at: optional string`

      When this activity occurred.

      format: date-time

    - `organization_id: optional string or null`

      Organization ID this activity is associated with

    - `organization_uuid: optional string or null`

      Organization UUID where the activity occurred. Null when the activity is not tied to an organization (for example, login and logout events or calls to the Compliance API).

    - `workspace_id: optional string or null`

      Tagged workspace ID, e.g. "wrkspc_01HX...". Optional because org-scoped credentials may not resolve a workspace at request time.

  - `PlatformAgentSessionThreadArchived object`

    A thread within an agent session was archived.

    - `type: optional "platform_agent_session_thread_archived"`

      default: platform_agent_session_thread_archived

    - `actor: APIActor or UserActor or UnauthenticatedUserActor or 9 more`

      - `APIActor object`

        - `type: optional "api_actor"`

          default: api_actor

        - `api_key_id: string`

        - `ip_address: string`

        - `user_agent: string`

      - `UserActor object`

        - `type: optional "user_actor"`

          default: user_actor

        - `email_address: string`

          format: email

        - `ip_address: string`

        - `user_agent: string`

        - `user_id: string`

      - `UnauthenticatedUserActor object`

        - `type: optional "unauthenticated_user_actor"`

          default: unauthenticated_user_actor

        - `ip_address: string`

        - `user_agent: string`

        - `unauthenticated_email_address: optional string or null`

          format: email

      - `AnthropicActor object`

        - `type: optional "anthropic_actor"`

          default: anthropic_actor

        - `email_address: optional string or null`

          format: email

      - `SystemActor object`

        Automated background processing performed by Anthropic systems, acting
        without a user or customer credential.

        - `type: optional "system_actor"`

          default: system_actor

        - `service: optional string or null`

          Name of the automated process that performed the action, when known.

      - `AgentActor object`

        An agent acting under its own identity rather than a user's.

        - `type: optional "agent_actor"`

          default: agent_actor

        - `agent_id: string`

          The agent's ID, such as "cagt_01HX...".

      - `AdminAPIKeyActor object`

        - `type: optional "admin_api_key_actor"`

          default: admin_api_key_actor

        - `admin_api_key_id: string`

        - `ip_address: string`

        - `user_agent: string`

      - `ServiceAccountActor object`

        - `type: optional "service_account_actor"`

          default: service_account_actor

        - `ip_address: string`

        - `service_account_id: string`

        - `user_agent: string`

      - `ScimDirectorySyncActor object`

        - `type: optional "scim_directory_sync_actor"`

          default: scim_directory_sync_actor

        - `directory_id: string`

        - `workos_event_id: string`

        - `idp_connection_type: optional string or null`

      - `FederatedIdentityActor object`

        A federated external workload authenticated via a verified OIDC token.

        Carries the verified issuer, subject, and audience claims from the
        presented JWT.

        - `type: optional "federated_identity_actor"`

          default: federated_identity_actor

        - `issuer: string`

        - `subject: string`

        - `audience: optional array of string`

        - `ip_address: optional string or null`

        - `user_agent: optional string or null`

      - `FederatedActor object`

        An external identity asserted by a trusted provider — a cloud-provider
        gateway or a customer-registered federation issuer — acting without an
        Anthropic-provisioned account or service account.

        - `type: optional "federated_actor"`

          default: federated_actor

        - `provider: Aws or Azure or Gcp or Oidc`

          - `Aws object`

            Asserting party: the AWS account the organization is bound to.

            - `type: optional "aws"`

              default: aws

            - `account_id: string`

            - `signed_principal: string`

              The AWS-signed ARN of the IAM principal that requested the token.

          - `Azure object`

            Asserting party: the Azure subscription the organization is bound to.

            - `type: optional "azure"`

              default: azure

            - `subscription_id: string`

          - `Gcp object`

            Asserting party: the GCP project the organization is bound to.

            - `type: optional "gcp"`

              default: gcp

            - `project_number: string`

          - `Oidc object`

            Asserting party: a customer-registered OIDC federation issuer.

            - `type: optional "oidc"`

              default: oidc

            - `issuer: optional string or null`

              The federation issuer's URL. Null when the presented credential failed verification.

        - `ip_address: optional string or null`

        - `subject: optional string or null`

          The provider's verified identifier for the caller; its form depends on the provider.

        - `user_agent: optional string or null`

      - `AttestedDeviceActor object`

        An attested mobile device authenticated via Apple App Attest.

        - `type: optional "attested_device_actor"`

          default: attested_device_actor

        - `external_client_id: string`

        - `kid_hash: string`

        - `ip_address: optional string or null`

        - `user_agent: optional string or null`

    - `session_id: string`

      The agent session the thread belongs to, e.g. "session_01HX...".

    - `thread_id: string`

      The thread that was archived, e.g. "thread_01HX...".

    - `id: optional string`

      Unique identifier for the activity e.g. 'activity_abcd1234'

    - `created_at: optional string`

      When this activity occurred.

      format: date-time

    - `organization_id: optional string or null`

      Organization ID this activity is associated with

    - `organization_uuid: optional string or null`

      Organization UUID where the activity occurred. Null when the activity is not tied to an organization (for example, login and logout events or calls to the Compliance API).

    - `workspace_id: optional string or null`

      Tagged workspace ID, e.g. "wrkspc_01HX...". Optional because org-scoped credentials may not resolve a workspace at request time.

  - `PlatformAgentSessionUpdated object`

    An agent session was updated on the API platform.

    - `type: optional "platform_agent_session_updated"`

      default: platform_agent_session_updated

    - `actor: APIActor or UserActor or UnauthenticatedUserActor or 9 more`

      - `APIActor object`

        - `type: optional "api_actor"`

          default: api_actor

        - `api_key_id: string`

        - `ip_address: string`

        - `user_agent: string`

      - `UserActor object`

        - `type: optional "user_actor"`

          default: user_actor

        - `email_address: string`

          format: email

        - `ip_address: string`

        - `user_agent: string`

        - `user_id: string`

      - `UnauthenticatedUserActor object`

        - `type: optional "unauthenticated_user_actor"`

          default: unauthenticated_user_actor

        - `ip_address: string`

        - `user_agent: string`

        - `unauthenticated_email_address: optional string or null`

          format: email

      - `AnthropicActor object`

        - `type: optional "anthropic_actor"`

          default: anthropic_actor

        - `email_address: optional string or null`

          format: email

      - `SystemActor object`

        Automated background processing performed by Anthropic systems, acting
        without a user or customer credential.

        - `type: optional "system_actor"`

          default: system_actor

        - `service: optional string or null`

          Name of the automated process that performed the action, when known.

      - `AgentActor object`

        An agent acting under its own identity rather than a user's.

        - `type: optional "agent_actor"`

          default: agent_actor

        - `agent_id: string`

          The agent's ID, such as "cagt_01HX...".

      - `AdminAPIKeyActor object`

        - `type: optional "admin_api_key_actor"`

          default: admin_api_key_actor

        - `admin_api_key_id: string`

        - `ip_address: string`

        - `user_agent: string`

      - `ServiceAccountActor object`

        - `type: optional "service_account_actor"`

          default: service_account_actor

        - `ip_address: string`

        - `service_account_id: string`

        - `user_agent: string`

      - `ScimDirectorySyncActor object`

        - `type: optional "scim_directory_sync_actor"`

          default: scim_directory_sync_actor

        - `directory_id: string`

        - `workos_event_id: string`

        - `idp_connection_type: optional string or null`

      - `FederatedIdentityActor object`

        A federated external workload authenticated via a verified OIDC token.

        Carries the verified issuer, subject, and audience claims from the
        presented JWT.

        - `type: optional "federated_identity_actor"`

          default: federated_identity_actor

        - `issuer: string`

        - `subject: string`

        - `audience: optional array of string`

        - `ip_address: optional string or null`

        - `user_agent: optional string or null`

      - `FederatedActor object`

        An external identity asserted by a trusted provider — a cloud-provider
        gateway or a customer-registered federation issuer — acting without an
        Anthropic-provisioned account or service account.

        - `type: optional "federated_actor"`

          default: federated_actor

        - `provider: Aws or Azure or Gcp or Oidc`

          - `Aws object`

            Asserting party: the AWS account the organization is bound to.

            - `type: optional "aws"`

              default: aws

            - `account_id: string`

            - `signed_principal: string`

              The AWS-signed ARN of the IAM principal that requested the token.

          - `Azure object`

            Asserting party: the Azure subscription the organization is bound to.

            - `type: optional "azure"`

              default: azure

            - `subscription_id: string`

          - `Gcp object`

            Asserting party: the GCP project the organization is bound to.

            - `type: optional "gcp"`

              default: gcp

            - `project_number: string`

          - `Oidc object`

            Asserting party: a customer-registered OIDC federation issuer.

            - `type: optional "oidc"`

              default: oidc

            - `issuer: optional string or null`

              The federation issuer's URL. Null when the presented credential failed verification.

        - `ip_address: optional string or null`

        - `subject: optional string or null`

          The provider's verified identifier for the caller; its form depends on the provider.

        - `user_agent: optional string or null`

      - `AttestedDeviceActor object`

        An attested mobile device authenticated via Apple App Attest.

        - `type: optional "attested_device_actor"`

          default: attested_device_actor

        - `external_client_id: string`

        - `kid_hash: string`

        - `ip_address: optional string or null`

        - `user_agent: optional string or null`

    - `session_id: string`

      The agent session that was updated, e.g. "session_01HX...".

    - `id: optional string`

      Unique identifier for the activity e.g. 'activity_abcd1234'

    - `created_at: optional string`

      When this activity occurred.

      format: date-time

    - `organization_id: optional string or null`

      Organization ID this activity is associated with

    - `organization_uuid: optional string or null`

      Organization UUID where the activity occurred. Null when the activity is not tied to an organization (for example, login and logout events or calls to the Compliance API).

    - `workspace_id: optional string or null`

      Tagged workspace ID, e.g. "wrkspc_01HX...". Optional because org-scoped credentials may not resolve a workspace at request time.

  - `PlatformAgentUpdated object`

    An agent was updated on the API platform.

    - `type: optional "platform_agent_updated"`

      default: platform_agent_updated

    - `actor: APIActor or UserActor or UnauthenticatedUserActor or 9 more`

      - `APIActor object`

        - `type: optional "api_actor"`

          default: api_actor

        - `api_key_id: string`

        - `ip_address: string`

        - `user_agent: string`

      - `UserActor object`

        - `type: optional "user_actor"`

          default: user_actor

        - `email_address: string`

          format: email

        - `ip_address: string`

        - `user_agent: string`

        - `user_id: string`

      - `UnauthenticatedUserActor object`

        - `type: optional "unauthenticated_user_actor"`

          default: unauthenticated_user_actor

        - `ip_address: string`

        - `user_agent: string`

        - `unauthenticated_email_address: optional string or null`

          format: email

      - `AnthropicActor object`

        - `type: optional "anthropic_actor"`

          default: anthropic_actor

        - `email_address: optional string or null`

          format: email

      - `SystemActor object`

        Automated background processing performed by Anthropic systems, acting
        without a user or customer credential.

        - `type: optional "system_actor"`

          default: system_actor

        - `service: optional string or null`

          Name of the automated process that performed the action, when known.

      - `AgentActor object`

        An agent acting under its own identity rather than a user's.

        - `type: optional "agent_actor"`

          default: agent_actor

        - `agent_id: string`

          The agent's ID, such as "cagt_01HX...".

      - `AdminAPIKeyActor object`

        - `type: optional "admin_api_key_actor"`

          default: admin_api_key_actor

        - `admin_api_key_id: string`

        - `ip_address: string`

        - `user_agent: string`

      - `ServiceAccountActor object`

        - `type: optional "service_account_actor"`

          default: service_account_actor

        - `ip_address: string`

        - `service_account_id: string`

        - `user_agent: string`

      - `ScimDirectorySyncActor object`

        - `type: optional "scim_directory_sync_actor"`

          default: scim_directory_sync_actor

        - `directory_id: string`

        - `workos_event_id: string`

        - `idp_connection_type: optional string or null`

      - `FederatedIdentityActor object`

        A federated external workload authenticated via a verified OIDC token.

        Carries the verified issuer, subject, and audience claims from the
        presented JWT.

        - `type: optional "federated_identity_actor"`

          default: federated_identity_actor

        - `issuer: string`

        - `subject: string`

        - `audience: optional array of string`

        - `ip_address: optional string or null`

        - `user_agent: optional string or null`

      - `FederatedActor object`

        An external identity asserted by a trusted provider — a cloud-provider
        gateway or a customer-registered federation issuer — acting without an
        Anthropic-provisioned account or service account.

        - `type: optional "federated_actor"`

          default: federated_actor

        - `provider: Aws or Azure or Gcp or Oidc`

          - `Aws object`

            Asserting party: the AWS account the organization is bound to.

            - `type: optional "aws"`

              default: aws

            - `account_id: string`

            - `signed_principal: string`

              The AWS-signed ARN of the IAM principal that requested the token.

          - `Azure object`

            Asserting party: the Azure subscription the organization is bound to.

            - `type: optional "azure"`

              default: azure

            - `subscription_id: string`

          - `Gcp object`

            Asserting party: the GCP project the organization is bound to.

            - `type: optional "gcp"`

              default: gcp

            - `project_number: string`

          - `Oidc object`

            Asserting party: a customer-registered OIDC federation issuer.

            - `type: optional "oidc"`

              default: oidc

            - `issuer: optional string or null`

              The federation issuer's URL. Null when the presented credential failed verification.

        - `ip_address: optional string or null`

        - `subject: optional string or null`

          The provider's verified identifier for the caller; its form depends on the provider.

        - `user_agent: optional string or null`

      - `AttestedDeviceActor object`

        An attested mobile device authenticated via Apple App Attest.

        - `type: optional "attested_device_actor"`

          default: attested_device_actor

        - `external_client_id: string`

        - `kid_hash: string`

        - `ip_address: optional string or null`

        - `user_agent: optional string or null`

    - `agent_id: string`

      The agent that was updated, e.g. "agent_01HX...".

    - `id: optional string`

      Unique identifier for the activity e.g. 'activity_abcd1234'

    - `created_at: optional string`

      When this activity occurred.

      format: date-time

    - `organization_id: optional string or null`

      Organization ID this activity is associated with

    - `organization_uuid: optional string or null`

      Organization UUID where the activity occurred. Null when the activity is not tied to an organization (for example, login and logout events or calls to the Compliance API).

    - `workspace_id: optional string or null`

      Tagged workspace ID, e.g. "wrkspc_01HX...". Optional because org-scoped credentials may not resolve a workspace at request time.

  - `PlatformAPIKeyCreated object`

    An API key was created.

    - `type: optional "platform_api_key_created"`

      default: platform_api_key_created

    - `actor: APIActor or UserActor or UnauthenticatedUserActor or 9 more`

      - `APIActor object`

        - `type: optional "api_actor"`

          default: api_actor

        - `api_key_id: string`

        - `ip_address: string`

        - `user_agent: string`

      - `UserActor object`

        - `type: optional "user_actor"`

          default: user_actor

        - `email_address: string`

          format: email

        - `ip_address: string`

        - `user_agent: string`

        - `user_id: string`

      - `UnauthenticatedUserActor object`

        - `type: optional "unauthenticated_user_actor"`

          default: unauthenticated_user_actor

        - `ip_address: string`

        - `user_agent: string`

        - `unauthenticated_email_address: optional string or null`

          format: email

      - `AnthropicActor object`

        - `type: optional "anthropic_actor"`

          default: anthropic_actor

        - `email_address: optional string or null`

          format: email

      - `SystemActor object`

        Automated background processing performed by Anthropic systems, acting
        without a user or customer credential.

        - `type: optional "system_actor"`

          default: system_actor

        - `service: optional string or null`

          Name of the automated process that performed the action, when known.

      - `AgentActor object`

        An agent acting under its own identity rather than a user's.

        - `type: optional "agent_actor"`

          default: agent_actor

        - `agent_id: string`

          The agent's ID, such as "cagt_01HX...".

      - `AdminAPIKeyActor object`

        - `type: optional "admin_api_key_actor"`

          default: admin_api_key_actor

        - `admin_api_key_id: string`

        - `ip_address: string`

        - `user_agent: string`

      - `ServiceAccountActor object`

        - `type: optional "service_account_actor"`

          default: service_account_actor

        - `ip_address: string`

        - `service_account_id: string`

        - `user_agent: string`

      - `ScimDirectorySyncActor object`

        - `type: optional "scim_directory_sync_actor"`

          default: scim_directory_sync_actor

        - `directory_id: string`

        - `workos_event_id: string`

        - `idp_connection_type: optional string or null`

      - `FederatedIdentityActor object`

        A federated external workload authenticated via a verified OIDC token.

        Carries the verified issuer, subject, and audience claims from the
        presented JWT.

        - `type: optional "federated_identity_actor"`

          default: federated_identity_actor

        - `issuer: string`

        - `subject: string`

        - `audience: optional array of string`

        - `ip_address: optional string or null`

        - `user_agent: optional string or null`

      - `FederatedActor object`

        An external identity asserted by a trusted provider — a cloud-provider
        gateway or a customer-registered federation issuer — acting without an
        Anthropic-provisioned account or service account.

        - `type: optional "federated_actor"`

          default: federated_actor

        - `provider: Aws or Azure or Gcp or Oidc`

          - `Aws object`

            Asserting party: the AWS account the organization is bound to.

            - `type: optional "aws"`

              default: aws

            - `account_id: string`

            - `signed_principal: string`

              The AWS-signed ARN of the IAM principal that requested the token.

          - `Azure object`

            Asserting party: the Azure subscription the organization is bound to.

            - `type: optional "azure"`

              default: azure

            - `subscription_id: string`

          - `Gcp object`

            Asserting party: the GCP project the organization is bound to.

            - `type: optional "gcp"`

              default: gcp

            - `project_number: string`

          - `Oidc object`

            Asserting party: a customer-registered OIDC federation issuer.

            - `type: optional "oidc"`

              default: oidc

            - `issuer: optional string or null`

              The federation issuer's URL. Null when the presented credential failed verification.

        - `ip_address: optional string or null`

        - `subject: optional string or null`

          The provider's verified identifier for the caller; its form depends on the provider.

        - `user_agent: optional string or null`

      - `AttestedDeviceActor object`

        An attested mobile device authenticated via Apple App Attest.

        - `type: optional "attested_device_actor"`

          default: attested_device_actor

        - `external_client_id: string`

        - `kid_hash: string`

        - `ip_address: optional string or null`

        - `user_agent: optional string or null`

    - `api_key_id: string`

      Tagged ID of the created API key

    - `id: optional string`

      Unique identifier for the activity e.g. 'activity_abcd1234'

    - `created_at: optional string`

      When this activity occurred.

      format: date-time

    - `organization_id: optional string or null`

      Organization ID this activity is associated with

    - `organization_uuid: optional string or null`

      Organization UUID where the activity occurred. Null when the activity is not tied to an organization (for example, login and logout events or calls to the Compliance API).

    - `principal_id: optional string or null`

      For an identity-linked API key, the tagged ID of the user (e.g. "user_01HX...") or service account (e.g. "svac_01HX...") the key acts as. Absent for keys not linked to an identity.

    - `principal_type: optional "service_account" or "unspecified" or "user" or null`

      For an identity-linked API key, the kind of identity the key acts as: "user" or "service_account". Absent for keys not linked to an identity.

      - `"service_account"`

      - `"unspecified"`

      - `"user"`

    - `scope: optional Organization or Workspace or null`

      Where the API key belongs: one workspace (`{"type": "workspace", "workspace_id": "wrkspc_..."}`, with the workspace's ID even when it is the organization's default workspace), or the whole organization (`{"type": "organization"}`) for an identity-linked API key that has no workspace. May be absent on activities recorded before this field was introduced.

      - `Organization object`

        The API key belongs to the whole organization and has no workspace.

        - `type: optional "organization"`

          default: organization

      - `Workspace object`

        The API key belongs to one workspace.

        - `type: optional "workspace"`

          default: workspace

        - `workspace_id: string`

          Tagged ID of the workspace the API key belongs to, including when that is the organization's default workspace.

  - `PlatformAPIKeyUpdated object`

    An API key was updated.

    - `type: optional "platform_api_key_updated"`

      default: platform_api_key_updated

    - `actor: APIActor or UserActor or UnauthenticatedUserActor or 9 more`

      - `APIActor object`

        - `type: optional "api_actor"`

          default: api_actor

        - `api_key_id: string`

        - `ip_address: string`

        - `user_agent: string`

      - `UserActor object`

        - `type: optional "user_actor"`

          default: user_actor

        - `email_address: string`

          format: email

        - `ip_address: string`

        - `user_agent: string`

        - `user_id: string`

      - `UnauthenticatedUserActor object`

        - `type: optional "unauthenticated_user_actor"`

          default: unauthenticated_user_actor

        - `ip_address: string`

        - `user_agent: string`

        - `unauthenticated_email_address: optional string or null`

          format: email

      - `AnthropicActor object`

        - `type: optional "anthropic_actor"`

          default: anthropic_actor

        - `email_address: optional string or null`

          format: email

      - `SystemActor object`

        Automated background processing performed by Anthropic systems, acting
        without a user or customer credential.

        - `type: optional "system_actor"`

          default: system_actor

        - `service: optional string or null`

          Name of the automated process that performed the action, when known.

      - `AgentActor object`

        An agent acting under its own identity rather than a user's.

        - `type: optional "agent_actor"`

          default: agent_actor

        - `agent_id: string`

          The agent's ID, such as "cagt_01HX...".

      - `AdminAPIKeyActor object`

        - `type: optional "admin_api_key_actor"`

          default: admin_api_key_actor

        - `admin_api_key_id: string`

        - `ip_address: string`

        - `user_agent: string`

      - `ServiceAccountActor object`

        - `type: optional "service_account_actor"`

          default: service_account_actor

        - `ip_address: string`

        - `service_account_id: string`

        - `user_agent: string`

      - `ScimDirectorySyncActor object`

        - `type: optional "scim_directory_sync_actor"`

          default: scim_directory_sync_actor

        - `directory_id: string`

        - `workos_event_id: string`

        - `idp_connection_type: optional string or null`

      - `FederatedIdentityActor object`

        A federated external workload authenticated via a verified OIDC token.

        Carries the verified issuer, subject, and audience claims from the
        presented JWT.

        - `type: optional "federated_identity_actor"`

          default: federated_identity_actor

        - `issuer: string`

        - `subject: string`

        - `audience: optional array of string`

        - `ip_address: optional string or null`

        - `user_agent: optional string or null`

      - `FederatedActor object`

        An external identity asserted by a trusted provider — a cloud-provider
        gateway or a customer-registered federation issuer — acting without an
        Anthropic-provisioned account or service account.

        - `type: optional "federated_actor"`

          default: federated_actor

        - `provider: Aws or Azure or Gcp or Oidc`

          - `Aws object`

            Asserting party: the AWS account the organization is bound to.

            - `type: optional "aws"`

              default: aws

            - `account_id: string`

            - `signed_principal: string`

              The AWS-signed ARN of the IAM principal that requested the token.

          - `Azure object`

            Asserting party: the Azure subscription the organization is bound to.

            - `type: optional "azure"`

              default: azure

            - `subscription_id: string`

          - `Gcp object`

            Asserting party: the GCP project the organization is bound to.

            - `type: optional "gcp"`

              default: gcp

            - `project_number: string`

          - `Oidc object`

            Asserting party: a customer-registered OIDC federation issuer.

            - `type: optional "oidc"`

              default: oidc

            - `issuer: optional string or null`

              The federation issuer's URL. Null when the presented credential failed verification.

        - `ip_address: optional string or null`

        - `subject: optional string or null`

          The provider's verified identifier for the caller; its form depends on the provider.

        - `user_agent: optional string or null`

      - `AttestedDeviceActor object`

        An attested mobile device authenticated via Apple App Attest.

        - `type: optional "attested_device_actor"`

          default: attested_device_actor

        - `external_client_id: string`

        - `kid_hash: string`

        - `ip_address: optional string or null`

        - `user_agent: optional string or null`

    - `api_key_id: string`

      Tagged ID of the updated API key

    - `id: optional string`

      Unique identifier for the activity e.g. 'activity_abcd1234'

    - `created_at: optional string`

      When this activity occurred.

      format: date-time

    - `organization_id: optional string or null`

      Organization ID this activity is associated with

    - `organization_uuid: optional string or null`

      Organization UUID where the activity occurred. Null when the activity is not tied to an organization (for example, login and logout events or calls to the Compliance API).

    - `updates: optional array of object`

      The field-level changes applied in this update

      - `type: "name" or "status" or "unspecified" or "workspace"`

        The API key field that changed

        - `"name"`

        - `"status"`

        - `"unspecified"`

        - `"workspace"`

      - `current_value: string`

        Field value immediately after this change

      - `previous_value: string`

        Field value immediately before this change

  - `PlatformAppAttestAuthentication object`

    An attested mobile device attempted to exchange an Apple App Attest assertion for Anthropic API credentials.

    - `type: optional "platform_app_attest_authentication"`

      default: platform_app_attest_authentication

    - `actor: APIActor or UserActor or UnauthenticatedUserActor or 9 more`

      - `APIActor object`

        - `type: optional "api_actor"`

          default: api_actor

        - `api_key_id: string`

        - `ip_address: string`

        - `user_agent: string`

      - `UserActor object`

        - `type: optional "user_actor"`

          default: user_actor

        - `email_address: string`

          format: email

        - `ip_address: string`

        - `user_agent: string`

        - `user_id: string`

      - `UnauthenticatedUserActor object`

        - `type: optional "unauthenticated_user_actor"`

          default: unauthenticated_user_actor

        - `ip_address: string`

        - `user_agent: string`

        - `unauthenticated_email_address: optional string or null`

          format: email

      - `AnthropicActor object`

        - `type: optional "anthropic_actor"`

          default: anthropic_actor

        - `email_address: optional string or null`

          format: email

      - `SystemActor object`

        Automated background processing performed by Anthropic systems, acting
        without a user or customer credential.

        - `type: optional "system_actor"`

          default: system_actor

        - `service: optional string or null`

          Name of the automated process that performed the action, when known.

      - `AgentActor object`

        An agent acting under its own identity rather than a user's.

        - `type: optional "agent_actor"`

          default: agent_actor

        - `agent_id: string`

          The agent's ID, such as "cagt_01HX...".

      - `AdminAPIKeyActor object`

        - `type: optional "admin_api_key_actor"`

          default: admin_api_key_actor

        - `admin_api_key_id: string`

        - `ip_address: string`

        - `user_agent: string`

      - `ServiceAccountActor object`

        - `type: optional "service_account_actor"`

          default: service_account_actor

        - `ip_address: string`

        - `service_account_id: string`

        - `user_agent: string`

      - `ScimDirectorySyncActor object`

        - `type: optional "scim_directory_sync_actor"`

          default: scim_directory_sync_actor

        - `directory_id: string`

        - `workos_event_id: string`

        - `idp_connection_type: optional string or null`

      - `FederatedIdentityActor object`

        A federated external workload authenticated via a verified OIDC token.

        Carries the verified issuer, subject, and audience claims from the
        presented JWT.

        - `type: optional "federated_identity_actor"`

          default: federated_identity_actor

        - `issuer: string`

        - `subject: string`

        - `audience: optional array of string`

        - `ip_address: optional string or null`

        - `user_agent: optional string or null`

      - `FederatedActor object`

        An external identity asserted by a trusted provider — a cloud-provider
        gateway or a customer-registered federation issuer — acting without an
        Anthropic-provisioned account or service account.

        - `type: optional "federated_actor"`

          default: federated_actor

        - `provider: Aws or Azure or Gcp or Oidc`

          - `Aws object`

            Asserting party: the AWS account the organization is bound to.

            - `type: optional "aws"`

              default: aws

            - `account_id: string`

            - `signed_principal: string`

              The AWS-signed ARN of the IAM principal that requested the token.

          - `Azure object`

            Asserting party: the Azure subscription the organization is bound to.

            - `type: optional "azure"`

              default: azure

            - `subscription_id: string`

          - `Gcp object`

            Asserting party: the GCP project the organization is bound to.

            - `type: optional "gcp"`

              default: gcp

            - `project_number: string`

          - `Oidc object`

            Asserting party: a customer-registered OIDC federation issuer.

            - `type: optional "oidc"`

              default: oidc

            - `issuer: optional string or null`

              The federation issuer's URL. Null when the presented credential failed verification.

        - `ip_address: optional string or null`

        - `subject: optional string or null`

          The provider's verified identifier for the caller; its form depends on the provider.

        - `user_agent: optional string or null`

      - `AttestedDeviceActor object`

        An attested mobile device authenticated via Apple App Attest.

        - `type: optional "attested_device_actor"`

          default: attested_device_actor

        - `external_client_id: string`

        - `kid_hash: string`

        - `ip_address: optional string or null`

        - `user_agent: optional string or null`

    - `id: optional string`

      Unique identifier for the activity e.g. 'activity_abcd1234'

    - `created_at: optional string`

      When this activity occurred.

      format: date-time

    - `event_data: optional object or null`

      Details of the authentication attempt.

      - `external_client_id: optional string or null`

        The registered external client the device presented, e.g. "clid_01HXZ4J2N8K5P7R9T3V6W1Y4M0".

      - `kid_hash: optional string or null`

        A truncated hash of the device's attested key identifier.

      - `workspace_id: optional string or null`

        The tagged ID of the workspace the minted token is bound to.

    - `organization_id: optional string or null`

      Organization ID this activity is associated with

    - `organization_uuid: optional string or null`

      Organization UUID where the activity occurred. Null when the activity is not tied to an organization (for example, login and logout events or calls to the Compliance API).

    - `request_id: optional string or null`

      The Anthropic API request identifier for correlation.

    - `status: optional object or null`

      The outcome of the token exchange.

      - `outcome: string`

        Whether the token exchange succeeded or was denied.

      - `reason: optional string or null`

        A short reason code when the exchange did not succeed.

  - `PlatformBillingUpgradedToPrepaid object`

    The organization's API billing was upgraded to the prepaid plan.

    - `type: optional "platform_billing_upgraded_to_prepaid"`

      default: platform_billing_upgraded_to_prepaid

    - `actor: APIActor or UserActor or UnauthenticatedUserActor or 9 more`

      - `APIActor object`

        - `type: optional "api_actor"`

          default: api_actor

        - `api_key_id: string`

        - `ip_address: string`

        - `user_agent: string`

      - `UserActor object`

        - `type: optional "user_actor"`

          default: user_actor

        - `email_address: string`

          format: email

        - `ip_address: string`

        - `user_agent: string`

        - `user_id: string`

      - `UnauthenticatedUserActor object`

        - `type: optional "unauthenticated_user_actor"`

          default: unauthenticated_user_actor

        - `ip_address: string`

        - `user_agent: string`

        - `unauthenticated_email_address: optional string or null`

          format: email

      - `AnthropicActor object`

        - `type: optional "anthropic_actor"`

          default: anthropic_actor

        - `email_address: optional string or null`

          format: email

      - `SystemActor object`

        Automated background processing performed by Anthropic systems, acting
        without a user or customer credential.

        - `type: optional "system_actor"`

          default: system_actor

        - `service: optional string or null`

          Name of the automated process that performed the action, when known.

      - `AgentActor object`

        An agent acting under its own identity rather than a user's.

        - `type: optional "agent_actor"`

          default: agent_actor

        - `agent_id: string`

          The agent's ID, such as "cagt_01HX...".

      - `AdminAPIKeyActor object`

        - `type: optional "admin_api_key_actor"`

          default: admin_api_key_actor

        - `admin_api_key_id: string`

        - `ip_address: string`

        - `user_agent: string`

      - `ServiceAccountActor object`

        - `type: optional "service_account_actor"`

          default: service_account_actor

        - `ip_address: string`

        - `service_account_id: string`

        - `user_agent: string`

      - `ScimDirectorySyncActor object`

        - `type: optional "scim_directory_sync_actor"`

          default: scim_directory_sync_actor

        - `directory_id: string`

        - `workos_event_id: string`

        - `idp_connection_type: optional string or null`

      - `FederatedIdentityActor object`

        A federated external workload authenticated via a verified OIDC token.

        Carries the verified issuer, subject, and audience claims from the
        presented JWT.

        - `type: optional "federated_identity_actor"`

          default: federated_identity_actor

        - `issuer: string`

        - `subject: string`

        - `audience: optional array of string`

        - `ip_address: optional string or null`

        - `user_agent: optional string or null`

      - `FederatedActor object`

        An external identity asserted by a trusted provider — a cloud-provider
        gateway or a customer-registered federation issuer — acting without an
        Anthropic-provisioned account or service account.

        - `type: optional "federated_actor"`

          default: federated_actor

        - `provider: Aws or Azure or Gcp or Oidc`

          - `Aws object`

            Asserting party: the AWS account the organization is bound to.

            - `type: optional "aws"`

              default: aws

            - `account_id: string`

            - `signed_principal: string`

              The AWS-signed ARN of the IAM principal that requested the token.

          - `Azure object`

            Asserting party: the Azure subscription the organization is bound to.

            - `type: optional "azure"`

              default: azure

            - `subscription_id: string`

          - `Gcp object`

            Asserting party: the GCP project the organization is bound to.

            - `type: optional "gcp"`

              default: gcp

            - `project_number: string`

          - `Oidc object`

            Asserting party: a customer-registered OIDC federation issuer.

            - `type: optional "oidc"`

              default: oidc

            - `issuer: optional string or null`

              The federation issuer's URL. Null when the presented credential failed verification.

        - `ip_address: optional string or null`

        - `subject: optional string or null`

          The provider's verified identifier for the caller; its form depends on the provider.

        - `user_agent: optional string or null`

      - `AttestedDeviceActor object`

        An attested mobile device authenticated via Apple App Attest.

        - `type: optional "attested_device_actor"`

          default: attested_device_actor

        - `external_client_id: string`

        - `kid_hash: string`

        - `ip_address: optional string or null`

        - `user_agent: optional string or null`

    - `previous_billing_type: string`

      The organization's billing type before this upgrade, for example "api_evaluation".

    - `id: optional string`

      Unique identifier for the activity e.g. 'activity_abcd1234'

    - `created_at: optional string`

      When this activity occurred.

      format: date-time

    - `organization_id: optional string or null`

      Organization ID this activity is associated with

    - `organization_uuid: optional string or null`

      Organization UUID where the activity occurred. Null when the activity is not tied to an organization (for example, login and logout events or calls to the Compliance API).

  - `PlatformClearanceWorkspaceGrantRequestCleared object`

    A workspace's clearance grant request was removed.

    - `type: optional "platform_clearance_workspace_grant_request_cleared"`

      default: platform_clearance_workspace_grant_request_cleared

    - `actor: APIActor or UserActor or UnauthenticatedUserActor or 9 more`

      - `APIActor object`

        - `type: optional "api_actor"`

          default: api_actor

        - `api_key_id: string`

        - `ip_address: string`

        - `user_agent: string`

      - `UserActor object`

        - `type: optional "user_actor"`

          default: user_actor

        - `email_address: string`

          format: email

        - `ip_address: string`

        - `user_agent: string`

        - `user_id: string`

      - `UnauthenticatedUserActor object`

        - `type: optional "unauthenticated_user_actor"`

          default: unauthenticated_user_actor

        - `ip_address: string`

        - `user_agent: string`

        - `unauthenticated_email_address: optional string or null`

          format: email

      - `AnthropicActor object`

        - `type: optional "anthropic_actor"`

          default: anthropic_actor

        - `email_address: optional string or null`

          format: email

      - `SystemActor object`

        Automated background processing performed by Anthropic systems, acting
        without a user or customer credential.

        - `type: optional "system_actor"`

          default: system_actor

        - `service: optional string or null`

          Name of the automated process that performed the action, when known.

      - `AgentActor object`

        An agent acting under its own identity rather than a user's.

        - `type: optional "agent_actor"`

          default: agent_actor

        - `agent_id: string`

          The agent's ID, such as "cagt_01HX...".

      - `AdminAPIKeyActor object`

        - `type: optional "admin_api_key_actor"`

          default: admin_api_key_actor

        - `admin_api_key_id: string`

        - `ip_address: string`

        - `user_agent: string`

      - `ServiceAccountActor object`

        - `type: optional "service_account_actor"`

          default: service_account_actor

        - `ip_address: string`

        - `service_account_id: string`

        - `user_agent: string`

      - `ScimDirectorySyncActor object`

        - `type: optional "scim_directory_sync_actor"`

          default: scim_directory_sync_actor

        - `directory_id: string`

        - `workos_event_id: string`

        - `idp_connection_type: optional string or null`

      - `FederatedIdentityActor object`

        A federated external workload authenticated via a verified OIDC token.

        Carries the verified issuer, subject, and audience claims from the
        presented JWT.

        - `type: optional "federated_identity_actor"`

          default: federated_identity_actor

        - `issuer: string`

        - `subject: string`

        - `audience: optional array of string`

        - `ip_address: optional string or null`

        - `user_agent: optional string or null`

      - `FederatedActor object`

        An external identity asserted by a trusted provider — a cloud-provider
        gateway or a customer-registered federation issuer — acting without an
        Anthropic-provisioned account or service account.

        - `type: optional "federated_actor"`

          default: federated_actor

        - `provider: Aws or Azure or Gcp or Oidc`

          - `Aws object`

            Asserting party: the AWS account the organization is bound to.

            - `type: optional "aws"`

              default: aws

            - `account_id: string`

            - `signed_principal: string`

              The AWS-signed ARN of the IAM principal that requested the token.

          - `Azure object`

            Asserting party: the Azure subscription the organization is bound to.

            - `type: optional "azure"`

              default: azure

            - `subscription_id: string`

          - `Gcp object`

            Asserting party: the GCP project the organization is bound to.

            - `type: optional "gcp"`

              default: gcp

            - `project_number: string`

          - `Oidc object`

            Asserting party: a customer-registered OIDC federation issuer.

            - `type: optional "oidc"`

              default: oidc

            - `issuer: optional string or null`

              The federation issuer's URL. Null when the presented credential failed verification.

        - `ip_address: optional string or null`

        - `subject: optional string or null`

          The provider's verified identifier for the caller; its form depends on the provider.

        - `user_agent: optional string or null`

      - `AttestedDeviceActor object`

        An attested mobile device authenticated via Apple App Attest.

        - `type: optional "attested_device_actor"`

          default: attested_device_actor

        - `external_client_id: string`

        - `kid_hash: string`

        - `ip_address: optional string or null`

        - `user_agent: optional string or null`

    - `grant_type: string`

      The clearance grant type

    - `workspace_id: string`

      Tagged ID of the workspace

    - `id: optional string`

      Unique identifier for the activity e.g. 'activity_abcd1234'

    - `created_at: optional string`

      When this activity occurred.

      format: date-time

    - `organization_id: optional string or null`

      Organization ID this activity is associated with

    - `organization_uuid: optional string or null`

      Organization UUID where the activity occurred. Null when the activity is not tied to an organization (for example, login and logout events or calls to the Compliance API).

  - `PlatformClearanceWorkspaceGrantRequestSet object`

    A workspace's clearance grant request was created or updated.

    - `type: optional "platform_clearance_workspace_grant_request_set"`

      default: platform_clearance_workspace_grant_request_set

    - `actor: APIActor or UserActor or UnauthenticatedUserActor or 9 more`

      - `APIActor object`

        - `type: optional "api_actor"`

          default: api_actor

        - `api_key_id: string`

        - `ip_address: string`

        - `user_agent: string`

      - `UserActor object`

        - `type: optional "user_actor"`

          default: user_actor

        - `email_address: string`

          format: email

        - `ip_address: string`

        - `user_agent: string`

        - `user_id: string`

      - `UnauthenticatedUserActor object`

        - `type: optional "unauthenticated_user_actor"`

          default: unauthenticated_user_actor

        - `ip_address: string`

        - `user_agent: string`

        - `unauthenticated_email_address: optional string or null`

          format: email

      - `AnthropicActor object`

        - `type: optional "anthropic_actor"`

          default: anthropic_actor

        - `email_address: optional string or null`

          format: email

      - `SystemActor object`

        Automated background processing performed by Anthropic systems, acting
        without a user or customer credential.

        - `type: optional "system_actor"`

          default: system_actor

        - `service: optional string or null`

          Name of the automated process that performed the action, when known.

      - `AgentActor object`

        An agent acting under its own identity rather than a user's.

        - `type: optional "agent_actor"`

          default: agent_actor

        - `agent_id: string`

          The agent's ID, such as "cagt_01HX...".

      - `AdminAPIKeyActor object`

        - `type: optional "admin_api_key_actor"`

          default: admin_api_key_actor

        - `admin_api_key_id: string`

        - `ip_address: string`

        - `user_agent: string`

      - `ServiceAccountActor object`

        - `type: optional "service_account_actor"`

          default: service_account_actor

        - `ip_address: string`

        - `service_account_id: string`

        - `user_agent: string`

      - `ScimDirectorySyncActor object`

        - `type: optional "scim_directory_sync_actor"`

          default: scim_directory_sync_actor

        - `directory_id: string`

        - `workos_event_id: string`

        - `idp_connection_type: optional string or null`

      - `FederatedIdentityActor object`

        A federated external workload authenticated via a verified OIDC token.

        Carries the verified issuer, subject, and audience claims from the
        presented JWT.

        - `type: optional "federated_identity_actor"`

          default: federated_identity_actor

        - `issuer: string`

        - `subject: string`

        - `audience: optional array of string`

        - `ip_address: optional string or null`

        - `user_agent: optional string or null`

      - `FederatedActor object`

        An external identity asserted by a trusted provider — a cloud-provider
        gateway or a customer-registered federation issuer — acting without an
        Anthropic-provisioned account or service account.

        - `type: optional "federated_actor"`

          default: federated_actor

        - `provider: Aws or Azure or Gcp or Oidc`

          - `Aws object`

            Asserting party: the AWS account the organization is bound to.

            - `type: optional "aws"`

              default: aws

            - `account_id: string`

            - `signed_principal: string`

              The AWS-signed ARN of the IAM principal that requested the token.

          - `Azure object`

            Asserting party: the Azure subscription the organization is bound to.

            - `type: optional "azure"`

              default: azure

            - `subscription_id: string`

          - `Gcp object`

            Asserting party: the GCP project the organization is bound to.

            - `type: optional "gcp"`

              default: gcp

            - `project_number: string`

          - `Oidc object`

            Asserting party: a customer-registered OIDC federation issuer.

            - `type: optional "oidc"`

              default: oidc

            - `issuer: optional string or null`

              The federation issuer's URL. Null when the presented credential failed verification.

        - `ip_address: optional string or null`

        - `subject: optional string or null`

          The provider's verified identifier for the caller; its form depends on the provider.

        - `user_agent: optional string or null`

      - `AttestedDeviceActor object`

        An attested mobile device authenticated via Apple App Attest.

        - `type: optional "attested_device_actor"`

          default: attested_device_actor

        - `external_client_id: string`

        - `kid_hash: string`

        - `ip_address: optional string or null`

        - `user_agent: optional string or null`

    - `grant_type: string`

      The clearance grant type

    - `opt_decision: "opt_in" or "opt_out" or "unspecified"`

      Whether the workspace is opted in or out of the grant

      - `"opt_in"`

      - `"opt_out"`

      - `"unspecified"`

    - `workspace_id: string`

      Tagged ID of the workspace

    - `id: optional string`

      Unique identifier for the activity e.g. 'activity_abcd1234'

    - `created_at: optional string`

      When this activity occurred.

      format: date-time

    - `organization_id: optional string or null`

      Organization ID this activity is associated with

    - `organization_uuid: optional string or null`

      Organization UUID where the activity occurred. Null when the activity is not tied to an organization (for example, login and logout events or calls to the Compliance API).

  - `PlatformClearanceWorkspaceProgramRequestCleared object`

    A workspace's clearance program assignment was removed.

    - `type: optional "platform_clearance_workspace_program_request_cleared"`

      default: platform_clearance_workspace_program_request_cleared

    - `actor: APIActor or UserActor or UnauthenticatedUserActor or 9 more`

      - `APIActor object`

        - `type: optional "api_actor"`

          default: api_actor

        - `api_key_id: string`

        - `ip_address: string`

        - `user_agent: string`

      - `UserActor object`

        - `type: optional "user_actor"`

          default: user_actor

        - `email_address: string`

          format: email

        - `ip_address: string`

        - `user_agent: string`

        - `user_id: string`

      - `UnauthenticatedUserActor object`

        - `type: optional "unauthenticated_user_actor"`

          default: unauthenticated_user_actor

        - `ip_address: string`

        - `user_agent: string`

        - `unauthenticated_email_address: optional string or null`

          format: email

      - `AnthropicActor object`

        - `type: optional "anthropic_actor"`

          default: anthropic_actor

        - `email_address: optional string or null`

          format: email

      - `SystemActor object`

        Automated background processing performed by Anthropic systems, acting
        without a user or customer credential.

        - `type: optional "system_actor"`

          default: system_actor

        - `service: optional string or null`

          Name of the automated process that performed the action, when known.

      - `AgentActor object`

        An agent acting under its own identity rather than a user's.

        - `type: optional "agent_actor"`

          default: agent_actor

        - `agent_id: string`

          The agent's ID, such as "cagt_01HX...".

      - `AdminAPIKeyActor object`

        - `type: optional "admin_api_key_actor"`

          default: admin_api_key_actor

        - `admin_api_key_id: string`

        - `ip_address: string`

        - `user_agent: string`

      - `ServiceAccountActor object`

        - `type: optional "service_account_actor"`

          default: service_account_actor

        - `ip_address: string`

        - `service_account_id: string`

        - `user_agent: string`

      - `ScimDirectorySyncActor object`

        - `type: optional "scim_directory_sync_actor"`

          default: scim_directory_sync_actor

        - `directory_id: string`

        - `workos_event_id: string`

        - `idp_connection_type: optional string or null`

      - `FederatedIdentityActor object`

        A federated external workload authenticated via a verified OIDC token.

        Carries the verified issuer, subject, and audience claims from the
        presented JWT.

        - `type: optional "federated_identity_actor"`

          default: federated_identity_actor

        - `issuer: string`

        - `subject: string`

        - `audience: optional array of string`

        - `ip_address: optional string or null`

        - `user_agent: optional string or null`

      - `FederatedActor object`

        An external identity asserted by a trusted provider — a cloud-provider
        gateway or a customer-registered federation issuer — acting without an
        Anthropic-provisioned account or service account.

        - `type: optional "federated_actor"`

          default: federated_actor

        - `provider: Aws or Azure or Gcp or Oidc`

          - `Aws object`

            Asserting party: the AWS account the organization is bound to.

            - `type: optional "aws"`

              default: aws

            - `account_id: string`

            - `signed_principal: string`

              The AWS-signed ARN of the IAM principal that requested the token.

          - `Azure object`

            Asserting party: the Azure subscription the organization is bound to.

            - `type: optional "azure"`

              default: azure

            - `subscription_id: string`

          - `Gcp object`

            Asserting party: the GCP project the organization is bound to.

            - `type: optional "gcp"`

              default: gcp

            - `project_number: string`

          - `Oidc object`

            Asserting party: a customer-registered OIDC federation issuer.

            - `type: optional "oidc"`

              default: oidc

            - `issuer: optional string or null`

              The federation issuer's URL. Null when the presented credential failed verification.

        - `ip_address: optional string or null`

        - `subject: optional string or null`

          The provider's verified identifier for the caller; its form depends on the provider.

        - `user_agent: optional string or null`

      - `AttestedDeviceActor object`

        An attested mobile device authenticated via Apple App Attest.

        - `type: optional "attested_device_actor"`

          default: attested_device_actor

        - `external_client_id: string`

        - `kid_hash: string`

        - `ip_address: optional string or null`

        - `user_agent: optional string or null`

    - `program_slug: string`

      The clearance program's identifier

    - `workspace_id: string`

      Tagged ID of the workspace

    - `id: optional string`

      Unique identifier for the activity e.g. 'activity_abcd1234'

    - `created_at: optional string`

      When this activity occurred.

      format: date-time

    - `organization_id: optional string or null`

      Organization ID this activity is associated with

    - `organization_uuid: optional string or null`

      Organization UUID where the activity occurred. Null when the activity is not tied to an organization (for example, login and logout events or calls to the Compliance API).

  - `PlatformClearanceWorkspaceProgramRequestSet object`

    A workspace's clearance program assignment was created or updated.

    - `type: optional "platform_clearance_workspace_program_request_set"`

      default: platform_clearance_workspace_program_request_set

    - `actor: APIActor or UserActor or UnauthenticatedUserActor or 9 more`

      - `APIActor object`

        - `type: optional "api_actor"`

          default: api_actor

        - `api_key_id: string`

        - `ip_address: string`

        - `user_agent: string`

      - `UserActor object`

        - `type: optional "user_actor"`

          default: user_actor

        - `email_address: string`

          format: email

        - `ip_address: string`

        - `user_agent: string`

        - `user_id: string`

      - `UnauthenticatedUserActor object`

        - `type: optional "unauthenticated_user_actor"`

          default: unauthenticated_user_actor

        - `ip_address: string`

        - `user_agent: string`

        - `unauthenticated_email_address: optional string or null`

          format: email

      - `AnthropicActor object`

        - `type: optional "anthropic_actor"`

          default: anthropic_actor

        - `email_address: optional string or null`

          format: email

      - `SystemActor object`

        Automated background processing performed by Anthropic systems, acting
        without a user or customer credential.

        - `type: optional "system_actor"`

          default: system_actor

        - `service: optional string or null`

          Name of the automated process that performed the action, when known.

      - `AgentActor object`

        An agent acting under its own identity rather than a user's.

        - `type: optional "agent_actor"`

          default: agent_actor

        - `agent_id: string`

          The agent's ID, such as "cagt_01HX...".

      - `AdminAPIKeyActor object`

        - `type: optional "admin_api_key_actor"`

          default: admin_api_key_actor

        - `admin_api_key_id: string`

        - `ip_address: string`

        - `user_agent: string`

      - `ServiceAccountActor object`

        - `type: optional "service_account_actor"`

          default: service_account_actor

        - `ip_address: string`

        - `service_account_id: string`

        - `user_agent: string`

      - `ScimDirectorySyncActor object`

        - `type: optional "scim_directory_sync_actor"`

          default: scim_directory_sync_actor

        - `directory_id: string`

        - `workos_event_id: string`

        - `idp_connection_type: optional string or null`

      - `FederatedIdentityActor object`

        A federated external workload authenticated via a verified OIDC token.

        Carries the verified issuer, subject, and audience claims from the
        presented JWT.

        - `type: optional "federated_identity_actor"`

          default: federated_identity_actor

        - `issuer: string`

        - `subject: string`

        - `audience: optional array of string`

        - `ip_address: optional string or null`

        - `user_agent: optional string or null`

      - `FederatedActor object`

        An external identity asserted by a trusted provider — a cloud-provider
        gateway or a customer-registered federation issuer — acting without an
        Anthropic-provisioned account or service account.

        - `type: optional "federated_actor"`

          default: federated_actor

        - `provider: Aws or Azure or Gcp or Oidc`

          - `Aws object`

            Asserting party: the AWS account the organization is bound to.

            - `type: optional "aws"`

              default: aws

            - `account_id: string`

            - `signed_principal: string`

              The AWS-signed ARN of the IAM principal that requested the token.

          - `Azure object`

            Asserting party: the Azure subscription the organization is bound to.

            - `type: optional "azure"`

              default: azure

            - `subscription_id: string`

          - `Gcp object`

            Asserting party: the GCP project the organization is bound to.

            - `type: optional "gcp"`

              default: gcp

            - `project_number: string`

          - `Oidc object`

            Asserting party: a customer-registered OIDC federation issuer.

            - `type: optional "oidc"`

              default: oidc

            - `issuer: optional string or null`

              The federation issuer's URL. Null when the presented credential failed verification.

        - `ip_address: optional string or null`

        - `subject: optional string or null`

          The provider's verified identifier for the caller; its form depends on the provider.

        - `user_agent: optional string or null`

      - `AttestedDeviceActor object`

        An attested mobile device authenticated via Apple App Attest.

        - `type: optional "attested_device_actor"`

          default: attested_device_actor

        - `external_client_id: string`

        - `kid_hash: string`

        - `ip_address: optional string or null`

        - `user_agent: optional string or null`

    - `opt_decision: "opt_in" or "opt_out" or "unspecified"`

      Whether the workspace is opted in or out of the program

      - `"opt_in"`

      - `"opt_out"`

      - `"unspecified"`

    - `program_slug: string`

      The clearance program's identifier

    - `workspace_id: string`

      Tagged ID of the workspace

    - `id: optional string`

      Unique identifier for the activity e.g. 'activity_abcd1234'

    - `created_at: optional string`

      When this activity occurred.

      format: date-time

    - `organization_id: optional string or null`

      Organization ID this activity is associated with

    - `organization_uuid: optional string or null`

      Organization UUID where the activity occurred. Null when the activity is not tied to an organization (for example, login and logout events or calls to the Compliance API).

  - `PlatformCostReportViewed object`

    The cost report was viewed.

    - `type: optional "platform_cost_report_viewed"`

      default: platform_cost_report_viewed

    - `actor: APIActor or UserActor or UnauthenticatedUserActor or 9 more`

      - `APIActor object`

        - `type: optional "api_actor"`

          default: api_actor

        - `api_key_id: string`

        - `ip_address: string`

        - `user_agent: string`

      - `UserActor object`

        - `type: optional "user_actor"`

          default: user_actor

        - `email_address: string`

          format: email

        - `ip_address: string`

        - `user_agent: string`

        - `user_id: string`

      - `UnauthenticatedUserActor object`

        - `type: optional "unauthenticated_user_actor"`

          default: unauthenticated_user_actor

        - `ip_address: string`

        - `user_agent: string`

        - `unauthenticated_email_address: optional string or null`

          format: email

      - `AnthropicActor object`

        - `type: optional "anthropic_actor"`

          default: anthropic_actor

        - `email_address: optional string or null`

          format: email

      - `SystemActor object`

        Automated background processing performed by Anthropic systems, acting
        without a user or customer credential.

        - `type: optional "system_actor"`

          default: system_actor

        - `service: optional string or null`

          Name of the automated process that performed the action, when known.

      - `AgentActor object`

        An agent acting under its own identity rather than a user's.

        - `type: optional "agent_actor"`

          default: agent_actor

        - `agent_id: string`

          The agent's ID, such as "cagt_01HX...".

      - `AdminAPIKeyActor object`

        - `type: optional "admin_api_key_actor"`

          default: admin_api_key_actor

        - `admin_api_key_id: string`

        - `ip_address: string`

        - `user_agent: string`

      - `ServiceAccountActor object`

        - `type: optional "service_account_actor"`

          default: service_account_actor

        - `ip_address: string`

        - `service_account_id: string`

        - `user_agent: string`

      - `ScimDirectorySyncActor object`

        - `type: optional "scim_directory_sync_actor"`

          default: scim_directory_sync_actor

        - `directory_id: string`

        - `workos_event_id: string`

        - `idp_connection_type: optional string or null`

      - `FederatedIdentityActor object`

        A federated external workload authenticated via a verified OIDC token.

        Carries the verified issuer, subject, and audience claims from the
        presented JWT.

        - `type: optional "federated_identity_actor"`

          default: federated_identity_actor

        - `issuer: string`

        - `subject: string`

        - `audience: optional array of string`

        - `ip_address: optional string or null`

        - `user_agent: optional string or null`

      - `FederatedActor object`

        An external identity asserted by a trusted provider — a cloud-provider
        gateway or a customer-registered federation issuer — acting without an
        Anthropic-provisioned account or service account.

        - `type: optional "federated_actor"`

          default: federated_actor

        - `provider: Aws or Azure or Gcp or Oidc`

          - `Aws object`

            Asserting party: the AWS account the organization is bound to.

            - `type: optional "aws"`

              default: aws

            - `account_id: string`

            - `signed_principal: string`

              The AWS-signed ARN of the IAM principal that requested the token.

          - `Azure object`

            Asserting party: the Azure subscription the organization is bound to.

            - `type: optional "azure"`

              default: azure

            - `subscription_id: string`

          - `Gcp object`

            Asserting party: the GCP project the organization is bound to.

            - `type: optional "gcp"`

              default: gcp

            - `project_number: string`

          - `Oidc object`

            Asserting party: a customer-registered OIDC federation issuer.

            - `type: optional "oidc"`

              default: oidc

            - `issuer: optional string or null`

              The federation issuer's URL. Null when the presented credential failed verification.

        - `ip_address: optional string or null`

        - `subject: optional string or null`

          The provider's verified identifier for the caller; its form depends on the provider.

        - `user_agent: optional string or null`

      - `AttestedDeviceActor object`

        An attested mobile device authenticated via Apple App Attest.

        - `type: optional "attested_device_actor"`

          default: attested_device_actor

        - `external_client_id: string`

        - `kid_hash: string`

        - `ip_address: optional string or null`

        - `user_agent: optional string or null`

    - `id: optional string`

      Unique identifier for the activity e.g. 'activity_abcd1234'

    - `created_at: optional string`

      When this activity occurred.

      format: date-time

    - `organization_id: optional string or null`

      Organization ID this activity is associated with

    - `organization_uuid: optional string or null`

      Organization UUID where the activity occurred. Null when the activity is not tied to an organization (for example, login and logout events or calls to the Compliance API).

  - `PlatformDreamArchived object`

    A Dream (asynchronous memory-consolidation job) was archived.

    - `type: optional "platform_dream_archived"`

      default: platform_dream_archived

    - `actor: APIActor or UserActor or UnauthenticatedUserActor or 9 more`

      - `APIActor object`

        - `type: optional "api_actor"`

          default: api_actor

        - `api_key_id: string`

        - `ip_address: string`

        - `user_agent: string`

      - `UserActor object`

        - `type: optional "user_actor"`

          default: user_actor

        - `email_address: string`

          format: email

        - `ip_address: string`

        - `user_agent: string`

        - `user_id: string`

      - `UnauthenticatedUserActor object`

        - `type: optional "unauthenticated_user_actor"`

          default: unauthenticated_user_actor

        - `ip_address: string`

        - `user_agent: string`

        - `unauthenticated_email_address: optional string or null`

          format: email

      - `AnthropicActor object`

        - `type: optional "anthropic_actor"`

          default: anthropic_actor

        - `email_address: optional string or null`

          format: email

      - `SystemActor object`

        Automated background processing performed by Anthropic systems, acting
        without a user or customer credential.

        - `type: optional "system_actor"`

          default: system_actor

        - `service: optional string or null`

          Name of the automated process that performed the action, when known.

      - `AgentActor object`

        An agent acting under its own identity rather than a user's.

        - `type: optional "agent_actor"`

          default: agent_actor

        - `agent_id: string`

          The agent's ID, such as "cagt_01HX...".

      - `AdminAPIKeyActor object`

        - `type: optional "admin_api_key_actor"`

          default: admin_api_key_actor

        - `admin_api_key_id: string`

        - `ip_address: string`

        - `user_agent: string`

      - `ServiceAccountActor object`

        - `type: optional "service_account_actor"`

          default: service_account_actor

        - `ip_address: string`

        - `service_account_id: string`

        - `user_agent: string`

      - `ScimDirectorySyncActor object`

        - `type: optional "scim_directory_sync_actor"`

          default: scim_directory_sync_actor

        - `directory_id: string`

        - `workos_event_id: string`

        - `idp_connection_type: optional string or null`

      - `FederatedIdentityActor object`

        A federated external workload authenticated via a verified OIDC token.

        Carries the verified issuer, subject, and audience claims from the
        presented JWT.

        - `type: optional "federated_identity_actor"`

          default: federated_identity_actor

        - `issuer: string`

        - `subject: string`

        - `audience: optional array of string`

        - `ip_address: optional string or null`

        - `user_agent: optional string or null`

      - `FederatedActor object`

        An external identity asserted by a trusted provider — a cloud-provider
        gateway or a customer-registered federation issuer — acting without an
        Anthropic-provisioned account or service account.

        - `type: optional "federated_actor"`

          default: federated_actor

        - `provider: Aws or Azure or Gcp or Oidc`

          - `Aws object`

            Asserting party: the AWS account the organization is bound to.

            - `type: optional "aws"`

              default: aws

            - `account_id: string`

            - `signed_principal: string`

              The AWS-signed ARN of the IAM principal that requested the token.

          - `Azure object`

            Asserting party: the Azure subscription the organization is bound to.

            - `type: optional "azure"`

              default: azure

            - `subscription_id: string`

          - `Gcp object`

            Asserting party: the GCP project the organization is bound to.

            - `type: optional "gcp"`

              default: gcp

            - `project_number: string`

          - `Oidc object`

            Asserting party: a customer-registered OIDC federation issuer.

            - `type: optional "oidc"`

              default: oidc

            - `issuer: optional string or null`

              The federation issuer's URL. Null when the presented credential failed verification.

        - `ip_address: optional string or null`

        - `subject: optional string or null`

          The provider's verified identifier for the caller; its form depends on the provider.

        - `user_agent: optional string or null`

      - `AttestedDeviceActor object`

        An attested mobile device authenticated via Apple App Attest.

        - `type: optional "attested_device_actor"`

          default: attested_device_actor

        - `external_client_id: string`

        - `kid_hash: string`

        - `ip_address: optional string or null`

        - `user_agent: optional string or null`

    - `dream_id: string`

      Tagged dream ID, e.g. "drm_01HX...".

    - `id: optional string`

      Unique identifier for the activity e.g. 'activity_abcd1234'

    - `created_at: optional string`

      When this activity occurred.

      format: date-time

    - `organization_id: optional string or null`

      Organization ID this activity is associated with

    - `organization_uuid: optional string or null`

      Organization UUID where the activity occurred. Null when the activity is not tied to an organization (for example, login and logout events or calls to the Compliance API).

    - `workspace_id: optional string or null`

      Tagged ID of the workspace the dream belongs to, e.g. "wrkspc_01HX...". For organization-scoped credentials this is the organization's default workspace.

  - `PlatformDreamCancelled object`

    A Dream (asynchronous memory-consolidation job) was cancelled before it completed.

    - `type: optional "platform_dream_cancelled"`

      default: platform_dream_cancelled

    - `actor: APIActor or UserActor or UnauthenticatedUserActor or 9 more`

      - `APIActor object`

        - `type: optional "api_actor"`

          default: api_actor

        - `api_key_id: string`

        - `ip_address: string`

        - `user_agent: string`

      - `UserActor object`

        - `type: optional "user_actor"`

          default: user_actor

        - `email_address: string`

          format: email

        - `ip_address: string`

        - `user_agent: string`

        - `user_id: string`

      - `UnauthenticatedUserActor object`

        - `type: optional "unauthenticated_user_actor"`

          default: unauthenticated_user_actor

        - `ip_address: string`

        - `user_agent: string`

        - `unauthenticated_email_address: optional string or null`

          format: email

      - `AnthropicActor object`

        - `type: optional "anthropic_actor"`

          default: anthropic_actor

        - `email_address: optional string or null`

          format: email

      - `SystemActor object`

        Automated background processing performed by Anthropic systems, acting
        without a user or customer credential.

        - `type: optional "system_actor"`

          default: system_actor

        - `service: optional string or null`

          Name of the automated process that performed the action, when known.

      - `AgentActor object`

        An agent acting under its own identity rather than a user's.

        - `type: optional "agent_actor"`

          default: agent_actor

        - `agent_id: string`

          The agent's ID, such as "cagt_01HX...".

      - `AdminAPIKeyActor object`

        - `type: optional "admin_api_key_actor"`

          default: admin_api_key_actor

        - `admin_api_key_id: string`

        - `ip_address: string`

        - `user_agent: string`

      - `ServiceAccountActor object`

        - `type: optional "service_account_actor"`

          default: service_account_actor

        - `ip_address: string`

        - `service_account_id: string`

        - `user_agent: string`

      - `ScimDirectorySyncActor object`

        - `type: optional "scim_directory_sync_actor"`

          default: scim_directory_sync_actor

        - `directory_id: string`

        - `workos_event_id: string`

        - `idp_connection_type: optional string or null`

      - `FederatedIdentityActor object`

        A federated external workload authenticated via a verified OIDC token.

        Carries the verified issuer, subject, and audience claims from the
        presented JWT.

        - `type: optional "federated_identity_actor"`

          default: federated_identity_actor

        - `issuer: string`

        - `subject: string`

        - `audience: optional array of string`

        - `ip_address: optional string or null`

        - `user_agent: optional string or null`

      - `FederatedActor object`

        An external identity asserted by a trusted provider — a cloud-provider
        gateway or a customer-registered federation issuer — acting without an
        Anthropic-provisioned account or service account.

        - `type: optional "federated_actor"`

          default: federated_actor

        - `provider: Aws or Azure or Gcp or Oidc`

          - `Aws object`

            Asserting party: the AWS account the organization is bound to.

            - `type: optional "aws"`

              default: aws

            - `account_id: string`

            - `signed_principal: string`

              The AWS-signed ARN of the IAM principal that requested the token.

          - `Azure object`

            Asserting party: the Azure subscription the organization is bound to.

            - `type: optional "azure"`

              default: azure

            - `subscription_id: string`

          - `Gcp object`

            Asserting party: the GCP project the organization is bound to.

            - `type: optional "gcp"`

              default: gcp

            - `project_number: string`

          - `Oidc object`

            Asserting party: a customer-registered OIDC federation issuer.

            - `type: optional "oidc"`

              default: oidc

            - `issuer: optional string or null`

              The federation issuer's URL. Null when the presented credential failed verification.

        - `ip_address: optional string or null`

        - `subject: optional string or null`

          The provider's verified identifier for the caller; its form depends on the provider.

        - `user_agent: optional string or null`

      - `AttestedDeviceActor object`

        An attested mobile device authenticated via Apple App Attest.

        - `type: optional "attested_device_actor"`

          default: attested_device_actor

        - `external_client_id: string`

        - `kid_hash: string`

        - `ip_address: optional string or null`

        - `user_agent: optional string or null`

    - `dream_id: string`

      Tagged dream ID, e.g. "drm_01HX...".

    - `id: optional string`

      Unique identifier for the activity e.g. 'activity_abcd1234'

    - `created_at: optional string`

      When this activity occurred.

      format: date-time

    - `organization_id: optional string or null`

      Organization ID this activity is associated with

    - `organization_uuid: optional string or null`

      Organization UUID where the activity occurred. Null when the activity is not tied to an organization (for example, login and logout events or calls to the Compliance API).

    - `workspace_id: optional string or null`

      Tagged ID of the workspace the dream belongs to, e.g. "wrkspc_01HX...". For organization-scoped credentials this is the organization's default workspace.

  - `PlatformDreamCreated object`

    A Dream (asynchronous memory-consolidation job) was created.

    - `type: optional "platform_dream_created"`

      default: platform_dream_created

    - `actor: APIActor or UserActor or UnauthenticatedUserActor or 9 more`

      - `APIActor object`

        - `type: optional "api_actor"`

          default: api_actor

        - `api_key_id: string`

        - `ip_address: string`

        - `user_agent: string`

      - `UserActor object`

        - `type: optional "user_actor"`

          default: user_actor

        - `email_address: string`

          format: email

        - `ip_address: string`

        - `user_agent: string`

        - `user_id: string`

      - `UnauthenticatedUserActor object`

        - `type: optional "unauthenticated_user_actor"`

          default: unauthenticated_user_actor

        - `ip_address: string`

        - `user_agent: string`

        - `unauthenticated_email_address: optional string or null`

          format: email

      - `AnthropicActor object`

        - `type: optional "anthropic_actor"`

          default: anthropic_actor

        - `email_address: optional string or null`

          format: email

      - `SystemActor object`

        Automated background processing performed by Anthropic systems, acting
        without a user or customer credential.

        - `type: optional "system_actor"`

          default: system_actor

        - `service: optional string or null`

          Name of the automated process that performed the action, when known.

      - `AgentActor object`

        An agent acting under its own identity rather than a user's.

        - `type: optional "agent_actor"`

          default: agent_actor

        - `agent_id: string`

          The agent's ID, such as "cagt_01HX...".

      - `AdminAPIKeyActor object`

        - `type: optional "admin_api_key_actor"`

          default: admin_api_key_actor

        - `admin_api_key_id: string`

        - `ip_address: string`

        - `user_agent: string`

      - `ServiceAccountActor object`

        - `type: optional "service_account_actor"`

          default: service_account_actor

        - `ip_address: string`

        - `service_account_id: string`

        - `user_agent: string`

      - `ScimDirectorySyncActor object`

        - `type: optional "scim_directory_sync_actor"`

          default: scim_directory_sync_actor

        - `directory_id: string`

        - `workos_event_id: string`

        - `idp_connection_type: optional string or null`

      - `FederatedIdentityActor object`

        A federated external workload authenticated via a verified OIDC token.

        Carries the verified issuer, subject, and audience claims from the
        presented JWT.

        - `type: optional "federated_identity_actor"`

          default: federated_identity_actor

        - `issuer: string`

        - `subject: string`

        - `audience: optional array of string`

        - `ip_address: optional string or null`

        - `user_agent: optional string or null`

      - `FederatedActor object`

        An external identity asserted by a trusted provider — a cloud-provider
        gateway or a customer-registered federation issuer — acting without an
        Anthropic-provisioned account or service account.

        - `type: optional "federated_actor"`

          default: federated_actor

        - `provider: Aws or Azure or Gcp or Oidc`

          - `Aws object`

            Asserting party: the AWS account the organization is bound to.

            - `type: optional "aws"`

              default: aws

            - `account_id: string`

            - `signed_principal: string`

              The AWS-signed ARN of the IAM principal that requested the token.

          - `Azure object`

            Asserting party: the Azure subscription the organization is bound to.

            - `type: optional "azure"`

              default: azure

            - `subscription_id: string`

          - `Gcp object`

            Asserting party: the GCP project the organization is bound to.

            - `type: optional "gcp"`

              default: gcp

            - `project_number: string`

          - `Oidc object`

            Asserting party: a customer-registered OIDC federation issuer.

            - `type: optional "oidc"`

              default: oidc

            - `issuer: optional string or null`

              The federation issuer's URL. Null when the presented credential failed verification.

        - `ip_address: optional string or null`

        - `subject: optional string or null`

          The provider's verified identifier for the caller; its form depends on the provider.

        - `user_agent: optional string or null`

      - `AttestedDeviceActor object`

        An attested mobile device authenticated via Apple App Attest.

        - `type: optional "attested_device_actor"`

          default: attested_device_actor

        - `external_client_id: string`

        - `kid_hash: string`

        - `ip_address: optional string or null`

        - `user_agent: optional string or null`

    - `dream_id: string`

      Tagged dream ID, e.g. "drm_01HX...".

    - `id: optional string`

      Unique identifier for the activity e.g. 'activity_abcd1234'

    - `created_at: optional string`

      When this activity occurred.

      format: date-time

    - `organization_id: optional string or null`

      Organization ID this activity is associated with

    - `organization_uuid: optional string or null`

      Organization UUID where the activity occurred. Null when the activity is not tied to an organization (for example, login and logout events or calls to the Compliance API).

    - `workspace_id: optional string or null`

      Tagged ID of the workspace the dream belongs to, e.g. "wrkspc_01HX...". For organization-scoped credentials this is the organization's default workspace.

  - `PlatformFederatedAuthentication object`

    A federated workload identity attempted to exchange an OIDC token for Anthropic API credentials, or an OAuth app attempted to authenticate with a token from its identity provider.

    - `type: optional "platform_federated_authentication"`

      default: platform_federated_authentication

    - `actor: APIActor or UserActor or UnauthenticatedUserActor or 9 more`

      - `APIActor object`

        - `type: optional "api_actor"`

          default: api_actor

        - `api_key_id: string`

        - `ip_address: string`

        - `user_agent: string`

      - `UserActor object`

        - `type: optional "user_actor"`

          default: user_actor

        - `email_address: string`

          format: email

        - `ip_address: string`

        - `user_agent: string`

        - `user_id: string`

      - `UnauthenticatedUserActor object`

        - `type: optional "unauthenticated_user_actor"`

          default: unauthenticated_user_actor

        - `ip_address: string`

        - `user_agent: string`

        - `unauthenticated_email_address: optional string or null`

          format: email

      - `AnthropicActor object`

        - `type: optional "anthropic_actor"`

          default: anthropic_actor

        - `email_address: optional string or null`

          format: email

      - `SystemActor object`

        Automated background processing performed by Anthropic systems, acting
        without a user or customer credential.

        - `type: optional "system_actor"`

          default: system_actor

        - `service: optional string or null`

          Name of the automated process that performed the action, when known.

      - `AgentActor object`

        An agent acting under its own identity rather than a user's.

        - `type: optional "agent_actor"`

          default: agent_actor

        - `agent_id: string`

          The agent's ID, such as "cagt_01HX...".

      - `AdminAPIKeyActor object`

        - `type: optional "admin_api_key_actor"`

          default: admin_api_key_actor

        - `admin_api_key_id: string`

        - `ip_address: string`

        - `user_agent: string`

      - `ServiceAccountActor object`

        - `type: optional "service_account_actor"`

          default: service_account_actor

        - `ip_address: string`

        - `service_account_id: string`

        - `user_agent: string`

      - `ScimDirectorySyncActor object`

        - `type: optional "scim_directory_sync_actor"`

          default: scim_directory_sync_actor

        - `directory_id: string`

        - `workos_event_id: string`

        - `idp_connection_type: optional string or null`

      - `FederatedIdentityActor object`

        A federated external workload authenticated via a verified OIDC token.

        Carries the verified issuer, subject, and audience claims from the
        presented JWT.

        - `type: optional "federated_identity_actor"`

          default: federated_identity_actor

        - `issuer: string`

        - `subject: string`

        - `audience: optional array of string`

        - `ip_address: optional string or null`

        - `user_agent: optional string or null`

      - `FederatedActor object`

        An external identity asserted by a trusted provider — a cloud-provider
        gateway or a customer-registered federation issuer — acting without an
        Anthropic-provisioned account or service account.

        - `type: optional "federated_actor"`

          default: federated_actor

        - `provider: Aws or Azure or Gcp or Oidc`

          - `Aws object`

            Asserting party: the AWS account the organization is bound to.

            - `type: optional "aws"`

              default: aws

            - `account_id: string`

            - `signed_principal: string`

              The AWS-signed ARN of the IAM principal that requested the token.

          - `Azure object`

            Asserting party: the Azure subscription the organization is bound to.

            - `type: optional "azure"`

              default: azure

            - `subscription_id: string`

          - `Gcp object`

            Asserting party: the GCP project the organization is bound to.

            - `type: optional "gcp"`

              default: gcp

            - `project_number: string`

          - `Oidc object`

            Asserting party: a customer-registered OIDC federation issuer.

            - `type: optional "oidc"`

              default: oidc

            - `issuer: optional string or null`

              The federation issuer's URL. Null when the presented credential failed verification.

        - `ip_address: optional string or null`

        - `subject: optional string or null`

          The provider's verified identifier for the caller; its form depends on the provider.

        - `user_agent: optional string or null`

      - `AttestedDeviceActor object`

        An attested mobile device authenticated via Apple App Attest.

        - `type: optional "attested_device_actor"`

          default: attested_device_actor

        - `external_client_id: string`

        - `kid_hash: string`

        - `ip_address: optional string or null`

        - `user_agent: optional string or null`

    - `id: optional string`

      Unique identifier for the activity e.g. 'activity_abcd1234'

    - `created_at: optional string`

      When this activity occurred.

      format: date-time

    - `event_data: optional object or null`

      Details of the authentication attempt.

      - `federation_rule_id: optional string or null`

        The federation rule that matched the request, e.g. "fdrl_01HXZ4J2N8K5P7R9T3V6W1Y4M0".

      - `issuer_id: optional string or null`

        The registered identity issuer for the request, e.g. "fdis_01HXZ4H5M3K8P1R7T9V2W6Y4N0".

      - `oauth_app_id: optional string or null`

        The OAuth app the caller requested to authenticate as, e.g. "clid_01HXZ4...". Absent when the caller was not authenticating as an OAuth app.

      - `oidc_token: optional object or null`

        Details of the presented OIDC token.

        - `claims: optional map[unknown] or null`

          The verified claims from the presented OIDC token.

        - `jti: optional string or null`

          The presented token's unique identifier (its `jti` claim).

      - `requested_service_account_id: optional string or null`

        The service account the caller requested to authenticate as, e.g. "svac_01HXZ4...".

    - `organization_id: optional string or null`

      Organization ID this activity is associated with

    - `organization_uuid: optional string or null`

      Organization UUID where the activity occurred. Null when the activity is not tied to an organization (for example, login and logout events or calls to the Compliance API).

    - `request_id: optional string or null`

      The Anthropic API request identifier for correlation, e.g. "req_01HXZ4K7M9P2QR5T8V6W3Y1N0B".

    - `resources: optional array of object`

      The resources involved in the exchange.

      - `type: string`

        The kind of resource involved in the exchange.

      - `id: string`

        The identifier of the resource involved in the exchange.

    - `status: optional object or null`

      The outcome of the token exchange.

      - `outcome: string`

        Whether the token exchange succeeded or was denied. For an OAuth app's attempt, "success" means that the app authenticated, not that credentials were issued.

      - `detail: optional string or null`

        A human-readable explanation when the exchange did not succeed. May contain values copied verbatim from the presented token's header (e.g. kid, alg) and error text; treat as caller-supplied free text.

      - `reason: optional string or null`

        A short reason code when the exchange did not succeed.

  - `PlatformFederationIssuerArchived object`

    An OIDC federation issuer was archived.

    - `type: optional "platform_federation_issuer_archived"`

      default: platform_federation_issuer_archived

    - `actor: APIActor or UserActor or UnauthenticatedUserActor or 9 more`

      - `APIActor object`

        - `type: optional "api_actor"`

          default: api_actor

        - `api_key_id: string`

        - `ip_address: string`

        - `user_agent: string`

      - `UserActor object`

        - `type: optional "user_actor"`

          default: user_actor

        - `email_address: string`

          format: email

        - `ip_address: string`

        - `user_agent: string`

        - `user_id: string`

      - `UnauthenticatedUserActor object`

        - `type: optional "unauthenticated_user_actor"`

          default: unauthenticated_user_actor

        - `ip_address: string`

        - `user_agent: string`

        - `unauthenticated_email_address: optional string or null`

          format: email

      - `AnthropicActor object`

        - `type: optional "anthropic_actor"`

          default: anthropic_actor

        - `email_address: optional string or null`

          format: email

      - `SystemActor object`

        Automated background processing performed by Anthropic systems, acting
        without a user or customer credential.

        - `type: optional "system_actor"`

          default: system_actor

        - `service: optional string or null`

          Name of the automated process that performed the action, when known.

      - `AgentActor object`

        An agent acting under its own identity rather than a user's.

        - `type: optional "agent_actor"`

          default: agent_actor

        - `agent_id: string`

          The agent's ID, such as "cagt_01HX...".

      - `AdminAPIKeyActor object`

        - `type: optional "admin_api_key_actor"`

          default: admin_api_key_actor

        - `admin_api_key_id: string`

        - `ip_address: string`

        - `user_agent: string`

      - `ServiceAccountActor object`

        - `type: optional "service_account_actor"`

          default: service_account_actor

        - `ip_address: string`

        - `service_account_id: string`

        - `user_agent: string`

      - `ScimDirectorySyncActor object`

        - `type: optional "scim_directory_sync_actor"`

          default: scim_directory_sync_actor

        - `directory_id: string`

        - `workos_event_id: string`

        - `idp_connection_type: optional string or null`

      - `FederatedIdentityActor object`

        A federated external workload authenticated via a verified OIDC token.

        Carries the verified issuer, subject, and audience claims from the
        presented JWT.

        - `type: optional "federated_identity_actor"`

          default: federated_identity_actor

        - `issuer: string`

        - `subject: string`

        - `audience: optional array of string`

        - `ip_address: optional string or null`

        - `user_agent: optional string or null`

      - `FederatedActor object`

        An external identity asserted by a trusted provider — a cloud-provider
        gateway or a customer-registered federation issuer — acting without an
        Anthropic-provisioned account or service account.

        - `type: optional "federated_actor"`

          default: federated_actor

        - `provider: Aws or Azure or Gcp or Oidc`

          - `Aws object`

            Asserting party: the AWS account the organization is bound to.

            - `type: optional "aws"`

              default: aws

            - `account_id: string`

            - `signed_principal: string`

              The AWS-signed ARN of the IAM principal that requested the token.

          - `Azure object`

            Asserting party: the Azure subscription the organization is bound to.

            - `type: optional "azure"`

              default: azure

            - `subscription_id: string`

          - `Gcp object`

            Asserting party: the GCP project the organization is bound to.

            - `type: optional "gcp"`

              default: gcp

            - `project_number: string`

          - `Oidc object`

            Asserting party: a customer-registered OIDC federation issuer.

            - `type: optional "oidc"`

              default: oidc

            - `issuer: optional string or null`

              The federation issuer's URL. Null when the presented credential failed verification.

        - `ip_address: optional string or null`

        - `subject: optional string or null`

          The provider's verified identifier for the caller; its form depends on the provider.

        - `user_agent: optional string or null`

      - `AttestedDeviceActor object`

        An attested mobile device authenticated via Apple App Attest.

        - `type: optional "attested_device_actor"`

          default: attested_device_actor

        - `external_client_id: string`

        - `kid_hash: string`

        - `ip_address: optional string or null`

        - `user_agent: optional string or null`

    - `federation_issuer_id: string`

      Tagged ID of the archived issuer

    - `id: optional string`

      Unique identifier for the activity e.g. 'activity_abcd1234'

    - `created_at: optional string`

      When this activity occurred.

      format: date-time

    - `organization_id: optional string or null`

      Organization ID this activity is associated with

    - `organization_uuid: optional string or null`

      Organization UUID where the activity occurred. Null when the activity is not tied to an organization (for example, login and logout events or calls to the Compliance API).

  - `PlatformFederationIssuerCreated object`

    An OIDC federation issuer was created, registering an external identity provider that federation rules can trust for workload authentication.

    - `type: optional "platform_federation_issuer_created"`

      default: platform_federation_issuer_created

    - `actor: APIActor or UserActor or UnauthenticatedUserActor or 9 more`

      - `APIActor object`

        - `type: optional "api_actor"`

          default: api_actor

        - `api_key_id: string`

        - `ip_address: string`

        - `user_agent: string`

      - `UserActor object`

        - `type: optional "user_actor"`

          default: user_actor

        - `email_address: string`

          format: email

        - `ip_address: string`

        - `user_agent: string`

        - `user_id: string`

      - `UnauthenticatedUserActor object`

        - `type: optional "unauthenticated_user_actor"`

          default: unauthenticated_user_actor

        - `ip_address: string`

        - `user_agent: string`

        - `unauthenticated_email_address: optional string or null`

          format: email

      - `AnthropicActor object`

        - `type: optional "anthropic_actor"`

          default: anthropic_actor

        - `email_address: optional string or null`

          format: email

      - `SystemActor object`

        Automated background processing performed by Anthropic systems, acting
        without a user or customer credential.

        - `type: optional "system_actor"`

          default: system_actor

        - `service: optional string or null`

          Name of the automated process that performed the action, when known.

      - `AgentActor object`

        An agent acting under its own identity rather than a user's.

        - `type: optional "agent_actor"`

          default: agent_actor

        - `agent_id: string`

          The agent's ID, such as "cagt_01HX...".

      - `AdminAPIKeyActor object`

        - `type: optional "admin_api_key_actor"`

          default: admin_api_key_actor

        - `admin_api_key_id: string`

        - `ip_address: string`

        - `user_agent: string`

      - `ServiceAccountActor object`

        - `type: optional "service_account_actor"`

          default: service_account_actor

        - `ip_address: string`

        - `service_account_id: string`

        - `user_agent: string`

      - `ScimDirectorySyncActor object`

        - `type: optional "scim_directory_sync_actor"`

          default: scim_directory_sync_actor

        - `directory_id: string`

        - `workos_event_id: string`

        - `idp_connection_type: optional string or null`

      - `FederatedIdentityActor object`

        A federated external workload authenticated via a verified OIDC token.

        Carries the verified issuer, subject, and audience claims from the
        presented JWT.

        - `type: optional "federated_identity_actor"`

          default: federated_identity_actor

        - `issuer: string`

        - `subject: string`

        - `audience: optional array of string`

        - `ip_address: optional string or null`

        - `user_agent: optional string or null`

      - `FederatedActor object`

        An external identity asserted by a trusted provider — a cloud-provider
        gateway or a customer-registered federation issuer — acting without an
        Anthropic-provisioned account or service account.

        - `type: optional "federated_actor"`

          default: federated_actor

        - `provider: Aws or Azure or Gcp or Oidc`

          - `Aws object`

            Asserting party: the AWS account the organization is bound to.

            - `type: optional "aws"`

              default: aws

            - `account_id: string`

            - `signed_principal: string`

              The AWS-signed ARN of the IAM principal that requested the token.

          - `Azure object`

            Asserting party: the Azure subscription the organization is bound to.

            - `type: optional "azure"`

              default: azure

            - `subscription_id: string`

          - `Gcp object`

            Asserting party: the GCP project the organization is bound to.

            - `type: optional "gcp"`

              default: gcp

            - `project_number: string`

          - `Oidc object`

            Asserting party: a customer-registered OIDC federation issuer.

            - `type: optional "oidc"`

              default: oidc

            - `issuer: optional string or null`

              The federation issuer's URL. Null when the presented credential failed verification.

        - `ip_address: optional string or null`

        - `subject: optional string or null`

          The provider's verified identifier for the caller; its form depends on the provider.

        - `user_agent: optional string or null`

      - `AttestedDeviceActor object`

        An attested mobile device authenticated via Apple App Attest.

        - `type: optional "attested_device_actor"`

          default: attested_device_actor

        - `external_client_id: string`

        - `kid_hash: string`

        - `ip_address: optional string or null`

        - `user_agent: optional string or null`

    - `federation_issuer_id: string`

      Tagged ID of the created issuer, e.g. "fdis_..."

    - `issuer_url: string`

      URL of the external OIDC identity provider that was registered

    - `jwks_source: string`

      How the issuer's token-signing keys are obtained — typically "discovery" (the issuer's OIDC discovery document), "explicit_url" (a fixed JWKS URL), or "inline" (keys supplied directly at registration). An unrecognized source is recorded verbatim.

    - `id: optional string`

      Unique identifier for the activity e.g. 'activity_abcd1234'

    - `created_at: optional string`

      When this activity occurred.

      format: date-time

    - `discovery_base: optional string or null`

      Base URL for the OIDC discovery document, if a custom base was registered. Only present when jwks_source is "discovery".

    - `jwks_url: optional string or null`

      The fixed URL where the issuer publishes its token-signing keys. Only present when jwks_source is "explicit_url".

    - `organization_id: optional string or null`

      Organization ID this activity is associated with

    - `organization_uuid: optional string or null`

      Organization UUID where the activity occurred. Null when the activity is not tied to an organization (for example, login and logout events or calls to the Compliance API).

  - `PlatformFederationIssuerUpdated object`

    An OIDC federation issuer was updated.

    - `type: optional "platform_federation_issuer_updated"`

      default: platform_federation_issuer_updated

    - `actor: APIActor or UserActor or UnauthenticatedUserActor or 9 more`

      - `APIActor object`

        - `type: optional "api_actor"`

          default: api_actor

        - `api_key_id: string`

        - `ip_address: string`

        - `user_agent: string`

      - `UserActor object`

        - `type: optional "user_actor"`

          default: user_actor

        - `email_address: string`

          format: email

        - `ip_address: string`

        - `user_agent: string`

        - `user_id: string`

      - `UnauthenticatedUserActor object`

        - `type: optional "unauthenticated_user_actor"`

          default: unauthenticated_user_actor

        - `ip_address: string`

        - `user_agent: string`

        - `unauthenticated_email_address: optional string or null`

          format: email

      - `AnthropicActor object`

        - `type: optional "anthropic_actor"`

          default: anthropic_actor

        - `email_address: optional string or null`

          format: email

      - `SystemActor object`

        Automated background processing performed by Anthropic systems, acting
        without a user or customer credential.

        - `type: optional "system_actor"`

          default: system_actor

        - `service: optional string or null`

          Name of the automated process that performed the action, when known.

      - `AgentActor object`

        An agent acting under its own identity rather than a user's.

        - `type: optional "agent_actor"`

          default: agent_actor

        - `agent_id: string`

          The agent's ID, such as "cagt_01HX...".

      - `AdminAPIKeyActor object`

        - `type: optional "admin_api_key_actor"`

          default: admin_api_key_actor

        - `admin_api_key_id: string`

        - `ip_address: string`

        - `user_agent: string`

      - `ServiceAccountActor object`

        - `type: optional "service_account_actor"`

          default: service_account_actor

        - `ip_address: string`

        - `service_account_id: string`

        - `user_agent: string`

      - `ScimDirectorySyncActor object`

        - `type: optional "scim_directory_sync_actor"`

          default: scim_directory_sync_actor

        - `directory_id: string`

        - `workos_event_id: string`

        - `idp_connection_type: optional string or null`

      - `FederatedIdentityActor object`

        A federated external workload authenticated via a verified OIDC token.

        Carries the verified issuer, subject, and audience claims from the
        presented JWT.

        - `type: optional "federated_identity_actor"`

          default: federated_identity_actor

        - `issuer: string`

        - `subject: string`

        - `audience: optional array of string`

        - `ip_address: optional string or null`

        - `user_agent: optional string or null`

      - `FederatedActor object`

        An external identity asserted by a trusted provider — a cloud-provider
        gateway or a customer-registered federation issuer — acting without an
        Anthropic-provisioned account or service account.

        - `type: optional "federated_actor"`

          default: federated_actor

        - `provider: Aws or Azure or Gcp or Oidc`

          - `Aws object`

            Asserting party: the AWS account the organization is bound to.

            - `type: optional "aws"`

              default: aws

            - `account_id: string`

            - `signed_principal: string`

              The AWS-signed ARN of the IAM principal that requested the token.

          - `Azure object`

            Asserting party: the Azure subscription the organization is bound to.

            - `type: optional "azure"`

              default: azure

            - `subscription_id: string`

          - `Gcp object`

            Asserting party: the GCP project the organization is bound to.

            - `type: optional "gcp"`

              default: gcp

            - `project_number: string`

          - `Oidc object`

            Asserting party: a customer-registered OIDC federation issuer.

            - `type: optional "oidc"`

              default: oidc

            - `issuer: optional string or null`

              The federation issuer's URL. Null when the presented credential failed verification.

        - `ip_address: optional string or null`

        - `subject: optional string or null`

          The provider's verified identifier for the caller; its form depends on the provider.

        - `user_agent: optional string or null`

      - `AttestedDeviceActor object`

        An attested mobile device authenticated via Apple App Attest.

        - `type: optional "attested_device_actor"`

          default: attested_device_actor

        - `external_client_id: string`

        - `kid_hash: string`

        - `ip_address: optional string or null`

        - `user_agent: optional string or null`

    - `federation_issuer_id: string`

      Tagged ID of the updated issuer

    - `id: optional string`

      Unique identifier for the activity e.g. 'activity_abcd1234'

    - `created_at: optional string`

      When this activity occurred.

      format: date-time

    - `organization_id: optional string or null`

      Organization ID this activity is associated with

    - `organization_uuid: optional string or null`

      Organization UUID where the activity occurred. Null when the activity is not tied to an organization (for example, login and logout events or calls to the Compliance API).

    - `updates: optional array of object`

      The field-level changes applied in this update

      - `type: "ca_cert_pem_sha256" or "check_jti" or "discovery_base" or 8 more`

        The OIDC federation issuer field that changed

        - `"ca_cert_pem_sha256"`

        - `"check_jti"`

        - `"discovery_base"`

        - `"issuer_url"`

        - `"jwks_keys_sha256"`

        - `"jwks_polling_disabled_at"`

        - `"jwks_source"`

        - `"jwks_url"`

        - `"max_jwt_lifetime_seconds"`

        - `"name"`

        - `"unspecified"`

      - `current_value: string`

        Field value immediately after this change

      - `previous_value: string`

        Field value immediately before this change

  - `PlatformFederationRuleArchived object`

    An OIDC federation rule was archived.

    - `type: optional "platform_federation_rule_archived"`

      default: platform_federation_rule_archived

    - `actor: APIActor or UserActor or UnauthenticatedUserActor or 9 more`

      - `APIActor object`

        - `type: optional "api_actor"`

          default: api_actor

        - `api_key_id: string`

        - `ip_address: string`

        - `user_agent: string`

      - `UserActor object`

        - `type: optional "user_actor"`

          default: user_actor

        - `email_address: string`

          format: email

        - `ip_address: string`

        - `user_agent: string`

        - `user_id: string`

      - `UnauthenticatedUserActor object`

        - `type: optional "unauthenticated_user_actor"`

          default: unauthenticated_user_actor

        - `ip_address: string`

        - `user_agent: string`

        - `unauthenticated_email_address: optional string or null`

          format: email

      - `AnthropicActor object`

        - `type: optional "anthropic_actor"`

          default: anthropic_actor

        - `email_address: optional string or null`

          format: email

      - `SystemActor object`

        Automated background processing performed by Anthropic systems, acting
        without a user or customer credential.

        - `type: optional "system_actor"`

          default: system_actor

        - `service: optional string or null`

          Name of the automated process that performed the action, when known.

      - `AgentActor object`

        An agent acting under its own identity rather than a user's.

        - `type: optional "agent_actor"`

          default: agent_actor

        - `agent_id: string`

          The agent's ID, such as "cagt_01HX...".

      - `AdminAPIKeyActor object`

        - `type: optional "admin_api_key_actor"`

          default: admin_api_key_actor

        - `admin_api_key_id: string`

        - `ip_address: string`

        - `user_agent: string`

      - `ServiceAccountActor object`

        - `type: optional "service_account_actor"`

          default: service_account_actor

        - `ip_address: string`

        - `service_account_id: string`

        - `user_agent: string`

      - `ScimDirectorySyncActor object`

        - `type: optional "scim_directory_sync_actor"`

          default: scim_directory_sync_actor

        - `directory_id: string`

        - `workos_event_id: string`

        - `idp_connection_type: optional string or null`

      - `FederatedIdentityActor object`

        A federated external workload authenticated via a verified OIDC token.

        Carries the verified issuer, subject, and audience claims from the
        presented JWT.

        - `type: optional "federated_identity_actor"`

          default: federated_identity_actor

        - `issuer: string`

        - `subject: string`

        - `audience: optional array of string`

        - `ip_address: optional string or null`

        - `user_agent: optional string or null`

      - `FederatedActor object`

        An external identity asserted by a trusted provider — a cloud-provider
        gateway or a customer-registered federation issuer — acting without an
        Anthropic-provisioned account or service account.

        - `type: optional "federated_actor"`

          default: federated_actor

        - `provider: Aws or Azure or Gcp or Oidc`

          - `Aws object`

            Asserting party: the AWS account the organization is bound to.

            - `type: optional "aws"`

              default: aws

            - `account_id: string`

            - `signed_principal: string`

              The AWS-signed ARN of the IAM principal that requested the token.

          - `Azure object`

            Asserting party: the Azure subscription the organization is bound to.

            - `type: optional "azure"`

              default: azure

            - `subscription_id: string`

          - `Gcp object`

            Asserting party: the GCP project the organization is bound to.

            - `type: optional "gcp"`

              default: gcp

            - `project_number: string`

          - `Oidc object`

            Asserting party: a customer-registered OIDC federation issuer.

            - `type: optional "oidc"`

              default: oidc

            - `issuer: optional string or null`

              The federation issuer's URL. Null when the presented credential failed verification.

        - `ip_address: optional string or null`

        - `subject: optional string or null`

          The provider's verified identifier for the caller; its form depends on the provider.

        - `user_agent: optional string or null`

      - `AttestedDeviceActor object`

        An attested mobile device authenticated via Apple App Attest.

        - `type: optional "attested_device_actor"`

          default: attested_device_actor

        - `external_client_id: string`

        - `kid_hash: string`

        - `ip_address: optional string or null`

        - `user_agent: optional string or null`

    - `federation_rule_id: string`

      Tagged ID of the archived rule

    - `id: optional string`

      Unique identifier for the activity e.g. 'activity_abcd1234'

    - `created_at: optional string`

      When this activity occurred.

      format: date-time

    - `organization_id: optional string or null`

      Organization ID this activity is associated with

    - `organization_uuid: optional string or null`

      Organization UUID where the activity occurred. Null when the activity is not tied to an organization (for example, login and logout events or calls to the Compliance API).

  - `PlatformFederationRuleCreated object`

    An OIDC federation rule was created, allowing tokens from a federation issuer to authenticate as a service account, a user or an OAuth app. Rules may additionally match on token claims or a condition expression, which are not included in this event.

    - `type: optional "platform_federation_rule_created"`

      default: platform_federation_rule_created

    - `actor: APIActor or UserActor or UnauthenticatedUserActor or 9 more`

      - `APIActor object`

        - `type: optional "api_actor"`

          default: api_actor

        - `api_key_id: string`

        - `ip_address: string`

        - `user_agent: string`

      - `UserActor object`

        - `type: optional "user_actor"`

          default: user_actor

        - `email_address: string`

          format: email

        - `ip_address: string`

        - `user_agent: string`

        - `user_id: string`

      - `UnauthenticatedUserActor object`

        - `type: optional "unauthenticated_user_actor"`

          default: unauthenticated_user_actor

        - `ip_address: string`

        - `user_agent: string`

        - `unauthenticated_email_address: optional string or null`

          format: email

      - `AnthropicActor object`

        - `type: optional "anthropic_actor"`

          default: anthropic_actor

        - `email_address: optional string or null`

          format: email

      - `SystemActor object`

        Automated background processing performed by Anthropic systems, acting
        without a user or customer credential.

        - `type: optional "system_actor"`

          default: system_actor

        - `service: optional string or null`

          Name of the automated process that performed the action, when known.

      - `AgentActor object`

        An agent acting under its own identity rather than a user's.

        - `type: optional "agent_actor"`

          default: agent_actor

        - `agent_id: string`

          The agent's ID, such as "cagt_01HX...".

      - `AdminAPIKeyActor object`

        - `type: optional "admin_api_key_actor"`

          default: admin_api_key_actor

        - `admin_api_key_id: string`

        - `ip_address: string`

        - `user_agent: string`

      - `ServiceAccountActor object`

        - `type: optional "service_account_actor"`

          default: service_account_actor

        - `ip_address: string`

        - `service_account_id: string`

        - `user_agent: string`

      - `ScimDirectorySyncActor object`

        - `type: optional "scim_directory_sync_actor"`

          default: scim_directory_sync_actor

        - `directory_id: string`

        - `workos_event_id: string`

        - `idp_connection_type: optional string or null`

      - `FederatedIdentityActor object`

        A federated external workload authenticated via a verified OIDC token.

        Carries the verified issuer, subject, and audience claims from the
        presented JWT.

        - `type: optional "federated_identity_actor"`

          default: federated_identity_actor

        - `issuer: string`

        - `subject: string`

        - `audience: optional array of string`

        - `ip_address: optional string or null`

        - `user_agent: optional string or null`

      - `FederatedActor object`

        An external identity asserted by a trusted provider — a cloud-provider
        gateway or a customer-registered federation issuer — acting without an
        Anthropic-provisioned account or service account.

        - `type: optional "federated_actor"`

          default: federated_actor

        - `provider: Aws or Azure or Gcp or Oidc`

          - `Aws object`

            Asserting party: the AWS account the organization is bound to.

            - `type: optional "aws"`

              default: aws

            - `account_id: string`

            - `signed_principal: string`

              The AWS-signed ARN of the IAM principal that requested the token.

          - `Azure object`

            Asserting party: the Azure subscription the organization is bound to.

            - `type: optional "azure"`

              default: azure

            - `subscription_id: string`

          - `Gcp object`

            Asserting party: the GCP project the organization is bound to.

            - `type: optional "gcp"`

              default: gcp

            - `project_number: string`

          - `Oidc object`

            Asserting party: a customer-registered OIDC federation issuer.

            - `type: optional "oidc"`

              default: oidc

            - `issuer: optional string or null`

              The federation issuer's URL. Null when the presented credential failed verification.

        - `ip_address: optional string or null`

        - `subject: optional string or null`

          The provider's verified identifier for the caller; its form depends on the provider.

        - `user_agent: optional string or null`

      - `AttestedDeviceActor object`

        An attested mobile device authenticated via Apple App Attest.

        - `type: optional "attested_device_actor"`

          default: attested_device_actor

        - `external_client_id: string`

        - `kid_hash: string`

        - `ip_address: optional string or null`

        - `user_agent: optional string or null`

    - `applies_to_all_workspaces: boolean`

      Whether the rule applies to all workspaces in the organization.

    - `federation_issuer_id: string`

      Tagged ID of the federation issuer the rule trusts

    - `federation_rule_id: string`

      Tagged ID of the created rule, e.g. "fdrl_..."

    - `oauth_scope: string`

      Space-separated OAuth scopes that tokens minted through the rule carry, e.g. "workspace:inference" or "org:admin". Empty when target_type is "oauth_app": such a rule issues no tokens.

    - `target_type: string`

      What the rule authenticates as — typically "service_account", "user" or "oauth_app". An unrecognized kind is recorded verbatim.

    - `id: optional string`

      Unique identifier for the activity e.g. 'activity_abcd1234'

    - `created_at: optional string`

      When this activity occurred.

      format: date-time

    - `match_audience: optional string or null`

      Token audience the rule matches, if one was set.

    - `match_subject_prefix: optional string or null`

      Matcher for the token's `sub` claim, if one was set: exact match unless the value ends with `*`, which makes it a prefix match. An empty value matches any subject. Example: "repo:acme/*".

    - `oauth_app_id: optional string or null`

      Tagged ID of the OAuth app the rule targets, e.g. "clid_...". Only present when target_type is "oauth_app".

    - `organization_id: optional string or null`

      Organization ID this activity is associated with

    - `organization_uuid: optional string or null`

      Organization UUID where the activity occurred. Null when the activity is not tied to an organization (for example, login and logout events or calls to the Compliance API).

    - `target_id: optional string or null`

      Tagged ID of the service account the rule authenticates as, e.g. "svac_...". Absent when target_type is "user": user rules identify the target by token-claim lookup rather than a fixed ID. Also absent when target_type is "oauth_app": oauth_app_id names the app.

    - `target_lookup_attr: optional string or null`

      Name of the rule attribute whose value resolves the target user. Only present when target_type is "user".

    - `workspace_id: optional string or null`

      Tagged ID of the workspace the rule references, if one was set. May be set alongside applies_to_all_workspaces, which takes precedence: the rule then covers every workspace in the organization.

  - `PlatformFederationRuleUpdated object`

    An OIDC federation rule was updated.

    - `type: optional "platform_federation_rule_updated"`

      default: platform_federation_rule_updated

    - `actor: APIActor or UserActor or UnauthenticatedUserActor or 9 more`

      - `APIActor object`

        - `type: optional "api_actor"`

          default: api_actor

        - `api_key_id: string`

        - `ip_address: string`

        - `user_agent: string`

      - `UserActor object`

        - `type: optional "user_actor"`

          default: user_actor

        - `email_address: string`

          format: email

        - `ip_address: string`

        - `user_agent: string`

        - `user_id: string`

      - `UnauthenticatedUserActor object`

        - `type: optional "unauthenticated_user_actor"`

          default: unauthenticated_user_actor

        - `ip_address: string`

        - `user_agent: string`

        - `unauthenticated_email_address: optional string or null`

          format: email

      - `AnthropicActor object`

        - `type: optional "anthropic_actor"`

          default: anthropic_actor

        - `email_address: optional string or null`

          format: email

      - `SystemActor object`

        Automated background processing performed by Anthropic systems, acting
        without a user or customer credential.

        - `type: optional "system_actor"`

          default: system_actor

        - `service: optional string or null`

          Name of the automated process that performed the action, when known.

      - `AgentActor object`

        An agent acting under its own identity rather than a user's.

        - `type: optional "agent_actor"`

          default: agent_actor

        - `agent_id: string`

          The agent's ID, such as "cagt_01HX...".

      - `AdminAPIKeyActor object`

        - `type: optional "admin_api_key_actor"`

          default: admin_api_key_actor

        - `admin_api_key_id: string`

        - `ip_address: string`

        - `user_agent: string`

      - `ServiceAccountActor object`

        - `type: optional "service_account_actor"`

          default: service_account_actor

        - `ip_address: string`

        - `service_account_id: string`

        - `user_agent: string`

      - `ScimDirectorySyncActor object`

        - `type: optional "scim_directory_sync_actor"`

          default: scim_directory_sync_actor

        - `directory_id: string`

        - `workos_event_id: string`

        - `idp_connection_type: optional string or null`

      - `FederatedIdentityActor object`

        A federated external workload authenticated via a verified OIDC token.

        Carries the verified issuer, subject, and audience claims from the
        presented JWT.

        - `type: optional "federated_identity_actor"`

          default: federated_identity_actor

        - `issuer: string`

        - `subject: string`

        - `audience: optional array of string`

        - `ip_address: optional string or null`

        - `user_agent: optional string or null`

      - `FederatedActor object`

        An external identity asserted by a trusted provider — a cloud-provider
        gateway or a customer-registered federation issuer — acting without an
        Anthropic-provisioned account or service account.

        - `type: optional "federated_actor"`

          default: federated_actor

        - `provider: Aws or Azure or Gcp or Oidc`

          - `Aws object`

            Asserting party: the AWS account the organization is bound to.

            - `type: optional "aws"`

              default: aws

            - `account_id: string`

            - `signed_principal: string`

              The AWS-signed ARN of the IAM principal that requested the token.

          - `Azure object`

            Asserting party: the Azure subscription the organization is bound to.

            - `type: optional "azure"`

              default: azure

            - `subscription_id: string`

          - `Gcp object`

            Asserting party: the GCP project the organization is bound to.

            - `type: optional "gcp"`

              default: gcp

            - `project_number: string`

          - `Oidc object`

            Asserting party: a customer-registered OIDC federation issuer.

            - `type: optional "oidc"`

              default: oidc

            - `issuer: optional string or null`

              The federation issuer's URL. Null when the presented credential failed verification.

        - `ip_address: optional string or null`

        - `subject: optional string or null`

          The provider's verified identifier for the caller; its form depends on the provider.

        - `user_agent: optional string or null`

      - `AttestedDeviceActor object`

        An attested mobile device authenticated via Apple App Attest.

        - `type: optional "attested_device_actor"`

          default: attested_device_actor

        - `external_client_id: string`

        - `kid_hash: string`

        - `ip_address: optional string or null`

        - `user_agent: optional string or null`

    - `federation_rule_id: string`

      Tagged ID of the updated rule

    - `id: optional string`

      Unique identifier for the activity e.g. 'activity_abcd1234'

    - `created_at: optional string`

      When this activity occurred.

      format: date-time

    - `organization_id: optional string or null`

      Organization ID this activity is associated with

    - `organization_uuid: optional string or null`

      Organization UUID where the activity occurred. Null when the activity is not tied to an organization (for example, login and logout events or calls to the Compliance API).

    - `updates: optional array of object`

      The field-level changes applied in this update

      - `type: "applies_to_all_workspaces" or "attributes" or "description" or 12 more`

        The OIDC federation rule field that changed

        - `"applies_to_all_workspaces"`

        - `"attributes"`

        - `"description"`

        - `"match_audience"`

        - `"match_claims"`

        - `"match_condition"`

        - `"match_subject_prefix"`

        - `"name"`

        - `"oauth_scope"`

        - `"target_id"`

        - `"target_lookup_attr"`

        - `"target_type"`

        - `"token_lifetime_seconds"`

        - `"unspecified"`

        - `"workspace_id"`

      - `current_value: string`

        Field value immediately after this change

      - `previous_value: string`

        Field value immediately before this change

  - `PlatformFederationRuleWorkspaceAdded object`

    A federation rule was enabled for a workspace.

    - `type: optional "platform_federation_rule_workspace_added"`

      default: platform_federation_rule_workspace_added

    - `actor: APIActor or UserActor or UnauthenticatedUserActor or 9 more`

      - `APIActor object`

        - `type: optional "api_actor"`

          default: api_actor

        - `api_key_id: string`

        - `ip_address: string`

        - `user_agent: string`

      - `UserActor object`

        - `type: optional "user_actor"`

          default: user_actor

        - `email_address: string`

          format: email

        - `ip_address: string`

        - `user_agent: string`

        - `user_id: string`

      - `UnauthenticatedUserActor object`

        - `type: optional "unauthenticated_user_actor"`

          default: unauthenticated_user_actor

        - `ip_address: string`

        - `user_agent: string`

        - `unauthenticated_email_address: optional string or null`

          format: email

      - `AnthropicActor object`

        - `type: optional "anthropic_actor"`

          default: anthropic_actor

        - `email_address: optional string or null`

          format: email

      - `SystemActor object`

        Automated background processing performed by Anthropic systems, acting
        without a user or customer credential.

        - `type: optional "system_actor"`

          default: system_actor

        - `service: optional string or null`

          Name of the automated process that performed the action, when known.

      - `AgentActor object`

        An agent acting under its own identity rather than a user's.

        - `type: optional "agent_actor"`

          default: agent_actor

        - `agent_id: string`

          The agent's ID, such as "cagt_01HX...".

      - `AdminAPIKeyActor object`

        - `type: optional "admin_api_key_actor"`

          default: admin_api_key_actor

        - `admin_api_key_id: string`

        - `ip_address: string`

        - `user_agent: string`

      - `ServiceAccountActor object`

        - `type: optional "service_account_actor"`

          default: service_account_actor

        - `ip_address: string`

        - `service_account_id: string`

        - `user_agent: string`

      - `ScimDirectorySyncActor object`

        - `type: optional "scim_directory_sync_actor"`

          default: scim_directory_sync_actor

        - `directory_id: string`

        - `workos_event_id: string`

        - `idp_connection_type: optional string or null`

      - `FederatedIdentityActor object`

        A federated external workload authenticated via a verified OIDC token.

        Carries the verified issuer, subject, and audience claims from the
        presented JWT.

        - `type: optional "federated_identity_actor"`

          default: federated_identity_actor

        - `issuer: string`

        - `subject: string`

        - `audience: optional array of string`

        - `ip_address: optional string or null`

        - `user_agent: optional string or null`

      - `FederatedActor object`

        An external identity asserted by a trusted provider — a cloud-provider
        gateway or a customer-registered federation issuer — acting without an
        Anthropic-provisioned account or service account.

        - `type: optional "federated_actor"`

          default: federated_actor

        - `provider: Aws or Azure or Gcp or Oidc`

          - `Aws object`

            Asserting party: the AWS account the organization is bound to.

            - `type: optional "aws"`

              default: aws

            - `account_id: string`

            - `signed_principal: string`

              The AWS-signed ARN of the IAM principal that requested the token.

          - `Azure object`

            Asserting party: the Azure subscription the organization is bound to.

            - `type: optional "azure"`

              default: azure

            - `subscription_id: string`

          - `Gcp object`

            Asserting party: the GCP project the organization is bound to.

            - `type: optional "gcp"`

              default: gcp

            - `project_number: string`

          - `Oidc object`

            Asserting party: a customer-registered OIDC federation issuer.

            - `type: optional "oidc"`

              default: oidc

            - `issuer: optional string or null`

              The federation issuer's URL. Null when the presented credential failed verification.

        - `ip_address: optional string or null`

        - `subject: optional string or null`

          The provider's verified identifier for the caller; its form depends on the provider.

        - `user_agent: optional string or null`

      - `AttestedDeviceActor object`

        An attested mobile device authenticated via Apple App Attest.

        - `type: optional "attested_device_actor"`

          default: attested_device_actor

        - `external_client_id: string`

        - `kid_hash: string`

        - `ip_address: optional string or null`

        - `user_agent: optional string or null`

    - `federation_rule_id: string`

      Tagged ID of the federation rule

    - `workspace_id: string`

      Tagged ID of the workspace the rule was enabled for

    - `id: optional string`

      Unique identifier for the activity e.g. 'activity_abcd1234'

    - `created_at: optional string`

      When this activity occurred.

      format: date-time

    - `organization_id: optional string or null`

      Organization ID this activity is associated with

    - `organization_uuid: optional string or null`

      Organization UUID where the activity occurred. Null when the activity is not tied to an organization (for example, login and logout events or calls to the Compliance API).

  - `PlatformFederationRuleWorkspaceRemoved object`

    A federation rule was disabled for a workspace.

    - `type: optional "platform_federation_rule_workspace_removed"`

      default: platform_federation_rule_workspace_removed

    - `actor: APIActor or UserActor or UnauthenticatedUserActor or 9 more`

      - `APIActor object`

        - `type: optional "api_actor"`

          default: api_actor

        - `api_key_id: string`

        - `ip_address: string`

        - `user_agent: string`

      - `UserActor object`

        - `type: optional "user_actor"`

          default: user_actor

        - `email_address: string`

          format: email

        - `ip_address: string`

        - `user_agent: string`

        - `user_id: string`

      - `UnauthenticatedUserActor object`

        - `type: optional "unauthenticated_user_actor"`

          default: unauthenticated_user_actor

        - `ip_address: string`

        - `user_agent: string`

        - `unauthenticated_email_address: optional string or null`

          format: email

      - `AnthropicActor object`

        - `type: optional "anthropic_actor"`

          default: anthropic_actor

        - `email_address: optional string or null`

          format: email

      - `SystemActor object`

        Automated background processing performed by Anthropic systems, acting
        without a user or customer credential.

        - `type: optional "system_actor"`

          default: system_actor

        - `service: optional string or null`

          Name of the automated process that performed the action, when known.

      - `AgentActor object`

        An agent acting under its own identity rather than a user's.

        - `type: optional "agent_actor"`

          default: agent_actor

        - `agent_id: string`

          The agent's ID, such as "cagt_01HX...".

      - `AdminAPIKeyActor object`

        - `type: optional "admin_api_key_actor"`

          default: admin_api_key_actor

        - `admin_api_key_id: string`

        - `ip_address: string`

        - `user_agent: string`

      - `ServiceAccountActor object`

        - `type: optional "service_account_actor"`

          default: service_account_actor

        - `ip_address: string`

        - `service_account_id: string`

        - `user_agent: string`

      - `ScimDirectorySyncActor object`

        - `type: optional "scim_directory_sync_actor"`

          default: scim_directory_sync_actor

        - `directory_id: string`

        - `workos_event_id: string`

        - `idp_connection_type: optional string or null`

      - `FederatedIdentityActor object`

        A federated external workload authenticated via a verified OIDC token.

        Carries the verified issuer, subject, and audience claims from the
        presented JWT.

        - `type: optional "federated_identity_actor"`

          default: federated_identity_actor

        - `issuer: string`

        - `subject: string`

        - `audience: optional array of string`

        - `ip_address: optional string or null`

        - `user_agent: optional string or null`

      - `FederatedActor object`

        An external identity asserted by a trusted provider — a cloud-provider
        gateway or a customer-registered federation issuer — acting without an
        Anthropic-provisioned account or service account.

        - `type: optional "federated_actor"`

          default: federated_actor

        - `provider: Aws or Azure or Gcp or Oidc`

          - `Aws object`

            Asserting party: the AWS account the organization is bound to.

            - `type: optional "aws"`

              default: aws

            - `account_id: string`

            - `signed_principal: string`

              The AWS-signed ARN of the IAM principal that requested the token.

          - `Azure object`

            Asserting party: the Azure subscription the organization is bound to.

            - `type: optional "azure"`

              default: azure

            - `subscription_id: string`

          - `Gcp object`

            Asserting party: the GCP project the organization is bound to.

            - `type: optional "gcp"`

              default: gcp

            - `project_number: string`

          - `Oidc object`

            Asserting party: a customer-registered OIDC federation issuer.

            - `type: optional "oidc"`

              default: oidc

            - `issuer: optional string or null`

              The federation issuer's URL. Null when the presented credential failed verification.

        - `ip_address: optional string or null`

        - `subject: optional string or null`

          The provider's verified identifier for the caller; its form depends on the provider.

        - `user_agent: optional string or null`

      - `AttestedDeviceActor object`

        An attested mobile device authenticated via Apple App Attest.

        - `type: optional "attested_device_actor"`

          default: attested_device_actor

        - `external_client_id: string`

        - `kid_hash: string`

        - `ip_address: optional string or null`

        - `user_agent: optional string or null`

    - `federation_rule_id: string`

      Tagged ID of the federation rule

    - `workspace_id: string`

      Tagged ID of the workspace the rule was disabled for

    - `id: optional string`

      Unique identifier for the activity e.g. 'activity_abcd1234'

    - `created_at: optional string`

      When this activity occurred.

      format: date-time

    - `organization_id: optional string or null`

      Organization ID this activity is associated with

    - `organization_uuid: optional string or null`

      Organization UUID where the activity occurred. Null when the activity is not tied to an organization (for example, login and logout events or calls to the Compliance API).

  - `PlatformFileContentDownloaded object`

    Activity logged when file content is downloaded via GET /v1/files/{file_id}/content.

    - `type: optional "platform_file_content_downloaded"`

      default: platform_file_content_downloaded

    - `actor: APIActor or UserActor or UnauthenticatedUserActor or 9 more`

      - `APIActor object`

        - `type: optional "api_actor"`

          default: api_actor

        - `api_key_id: string`

        - `ip_address: string`

        - `user_agent: string`

      - `UserActor object`

        - `type: optional "user_actor"`

          default: user_actor

        - `email_address: string`

          format: email

        - `ip_address: string`

        - `user_agent: string`

        - `user_id: string`

      - `UnauthenticatedUserActor object`

        - `type: optional "unauthenticated_user_actor"`

          default: unauthenticated_user_actor

        - `ip_address: string`

        - `user_agent: string`

        - `unauthenticated_email_address: optional string or null`

          format: email

      - `AnthropicActor object`

        - `type: optional "anthropic_actor"`

          default: anthropic_actor

        - `email_address: optional string or null`

          format: email

      - `SystemActor object`

        Automated background processing performed by Anthropic systems, acting
        without a user or customer credential.

        - `type: optional "system_actor"`

          default: system_actor

        - `service: optional string or null`

          Name of the automated process that performed the action, when known.

      - `AgentActor object`

        An agent acting under its own identity rather than a user's.

        - `type: optional "agent_actor"`

          default: agent_actor

        - `agent_id: string`

          The agent's ID, such as "cagt_01HX...".

      - `AdminAPIKeyActor object`

        - `type: optional "admin_api_key_actor"`

          default: admin_api_key_actor

        - `admin_api_key_id: string`

        - `ip_address: string`

        - `user_agent: string`

      - `ServiceAccountActor object`

        - `type: optional "service_account_actor"`

          default: service_account_actor

        - `ip_address: string`

        - `service_account_id: string`

        - `user_agent: string`

      - `ScimDirectorySyncActor object`

        - `type: optional "scim_directory_sync_actor"`

          default: scim_directory_sync_actor

        - `directory_id: string`

        - `workos_event_id: string`

        - `idp_connection_type: optional string or null`

      - `FederatedIdentityActor object`

        A federated external workload authenticated via a verified OIDC token.

        Carries the verified issuer, subject, and audience claims from the
        presented JWT.

        - `type: optional "federated_identity_actor"`

          default: federated_identity_actor

        - `issuer: string`

        - `subject: string`

        - `audience: optional array of string`

        - `ip_address: optional string or null`

        - `user_agent: optional string or null`

      - `FederatedActor object`

        An external identity asserted by a trusted provider — a cloud-provider
        gateway or a customer-registered federation issuer — acting without an
        Anthropic-provisioned account or service account.

        - `type: optional "federated_actor"`

          default: federated_actor

        - `provider: Aws or Azure or Gcp or Oidc`

          - `Aws object`

            Asserting party: the AWS account the organization is bound to.

            - `type: optional "aws"`

              default: aws

            - `account_id: string`

            - `signed_principal: string`

              The AWS-signed ARN of the IAM principal that requested the token.

          - `Azure object`

            Asserting party: the Azure subscription the organization is bound to.

            - `type: optional "azure"`

              default: azure

            - `subscription_id: string`

          - `Gcp object`

            Asserting party: the GCP project the organization is bound to.

            - `type: optional "gcp"`

              default: gcp

            - `project_number: string`

          - `Oidc object`

            Asserting party: a customer-registered OIDC federation issuer.

            - `type: optional "oidc"`

              default: oidc

            - `issuer: optional string or null`

              The federation issuer's URL. Null when the presented credential failed verification.

        - `ip_address: optional string or null`

        - `subject: optional string or null`

          The provider's verified identifier for the caller; its form depends on the provider.

        - `user_agent: optional string or null`

      - `AttestedDeviceActor object`

        An attested mobile device authenticated via Apple App Attest.

        - `type: optional "attested_device_actor"`

          default: attested_device_actor

        - `external_client_id: string`

        - `kid_hash: string`

        - `ip_address: optional string or null`

        - `user_agent: optional string or null`

    - `file_id: string`

      The tagged ID of the downloaded file

    - `id: optional string`

      Unique identifier for the activity e.g. 'activity_abcd1234'

    - `created_at: optional string`

      When this activity occurred.

      format: date-time

    - `organization_id: optional string or null`

      Organization ID this activity is associated with

    - `organization_uuid: optional string or null`

      Organization UUID where the activity occurred. Null when the activity is not tied to an organization (for example, login and logout events or calls to the Compliance API).

  - `PlatformFileDeleted object`

    Activity logged when a file is deleted via DELETE /v1/files/{file_id}.

    - `type: optional "platform_file_deleted"`

      default: platform_file_deleted

    - `actor: APIActor or UserActor or UnauthenticatedUserActor or 9 more`

      - `APIActor object`

        - `type: optional "api_actor"`

          default: api_actor

        - `api_key_id: string`

        - `ip_address: string`

        - `user_agent: string`

      - `UserActor object`

        - `type: optional "user_actor"`

          default: user_actor

        - `email_address: string`

          format: email

        - `ip_address: string`

        - `user_agent: string`

        - `user_id: string`

      - `UnauthenticatedUserActor object`

        - `type: optional "unauthenticated_user_actor"`

          default: unauthenticated_user_actor

        - `ip_address: string`

        - `user_agent: string`

        - `unauthenticated_email_address: optional string or null`

          format: email

      - `AnthropicActor object`

        - `type: optional "anthropic_actor"`

          default: anthropic_actor

        - `email_address: optional string or null`

          format: email

      - `SystemActor object`

        Automated background processing performed by Anthropic systems, acting
        without a user or customer credential.

        - `type: optional "system_actor"`

          default: system_actor

        - `service: optional string or null`

          Name of the automated process that performed the action, when known.

      - `AgentActor object`

        An agent acting under its own identity rather than a user's.

        - `type: optional "agent_actor"`

          default: agent_actor

        - `agent_id: string`

          The agent's ID, such as "cagt_01HX...".

      - `AdminAPIKeyActor object`

        - `type: optional "admin_api_key_actor"`

          default: admin_api_key_actor

        - `admin_api_key_id: string`

        - `ip_address: string`

        - `user_agent: string`

      - `ServiceAccountActor object`

        - `type: optional "service_account_actor"`

          default: service_account_actor

        - `ip_address: string`

        - `service_account_id: string`

        - `user_agent: string`

      - `ScimDirectorySyncActor object`

        - `type: optional "scim_directory_sync_actor"`

          default: scim_directory_sync_actor

        - `directory_id: string`

        - `workos_event_id: string`

        - `idp_connection_type: optional string or null`

      - `FederatedIdentityActor object`

        A federated external workload authenticated via a verified OIDC token.

        Carries the verified issuer, subject, and audience claims from the
        presented JWT.

        - `type: optional "federated_identity_actor"`

          default: federated_identity_actor

        - `issuer: string`

        - `subject: string`

        - `audience: optional array of string`

        - `ip_address: optional string or null`

        - `user_agent: optional string or null`

      - `FederatedActor object`

        An external identity asserted by a trusted provider — a cloud-provider
        gateway or a customer-registered federation issuer — acting without an
        Anthropic-provisioned account or service account.

        - `type: optional "federated_actor"`

          default: federated_actor

        - `provider: Aws or Azure or Gcp or Oidc`

          - `Aws object`

            Asserting party: the AWS account the organization is bound to.

            - `type: optional "aws"`

              default: aws

            - `account_id: string`

            - `signed_principal: string`

              The AWS-signed ARN of the IAM principal that requested the token.

          - `Azure object`

            Asserting party: the Azure subscription the organization is bound to.

            - `type: optional "azure"`

              default: azure

            - `subscription_id: string`

          - `Gcp object`

            Asserting party: the GCP project the organization is bound to.

            - `type: optional "gcp"`

              default: gcp

            - `project_number: string`

          - `Oidc object`

            Asserting party: a customer-registered OIDC federation issuer.

            - `type: optional "oidc"`

              default: oidc

            - `issuer: optional string or null`

              The federation issuer's URL. Null when the presented credential failed verification.

        - `ip_address: optional string or null`

        - `subject: optional string or null`

          The provider's verified identifier for the caller; its form depends on the provider.

        - `user_agent: optional string or null`

      - `AttestedDeviceActor object`

        An attested mobile device authenticated via Apple App Attest.

        - `type: optional "attested_device_actor"`

          default: attested_device_actor

        - `external_client_id: string`

        - `kid_hash: string`

        - `ip_address: optional string or null`

        - `user_agent: optional string or null`

    - `file_id: string`

      The tagged ID of the deleted file

    - `id: optional string`

      Unique identifier for the activity e.g. 'activity_abcd1234'

    - `created_at: optional string`

      When this activity occurred.

      format: date-time

    - `organization_id: optional string or null`

      Organization ID this activity is associated with

    - `organization_uuid: optional string or null`

      Organization UUID where the activity occurred. Null when the activity is not tied to an organization (for example, login and logout events or calls to the Compliance API).

  - `PlatformFileUploaded object`

    Activity logged when a file is uploaded via POST /v1/files.

    - `type: optional "platform_file_uploaded"`

      default: platform_file_uploaded

    - `actor: APIActor or UserActor or UnauthenticatedUserActor or 9 more`

      - `APIActor object`

        - `type: optional "api_actor"`

          default: api_actor

        - `api_key_id: string`

        - `ip_address: string`

        - `user_agent: string`

      - `UserActor object`

        - `type: optional "user_actor"`

          default: user_actor

        - `email_address: string`

          format: email

        - `ip_address: string`

        - `user_agent: string`

        - `user_id: string`

      - `UnauthenticatedUserActor object`

        - `type: optional "unauthenticated_user_actor"`

          default: unauthenticated_user_actor

        - `ip_address: string`

        - `user_agent: string`

        - `unauthenticated_email_address: optional string or null`

          format: email

      - `AnthropicActor object`

        - `type: optional "anthropic_actor"`

          default: anthropic_actor

        - `email_address: optional string or null`

          format: email

      - `SystemActor object`

        Automated background processing performed by Anthropic systems, acting
        without a user or customer credential.

        - `type: optional "system_actor"`

          default: system_actor

        - `service: optional string or null`

          Name of the automated process that performed the action, when known.

      - `AgentActor object`

        An agent acting under its own identity rather than a user's.

        - `type: optional "agent_actor"`

          default: agent_actor

        - `agent_id: string`

          The agent's ID, such as "cagt_01HX...".

      - `AdminAPIKeyActor object`

        - `type: optional "admin_api_key_actor"`

          default: admin_api_key_actor

        - `admin_api_key_id: string`

        - `ip_address: string`

        - `user_agent: string`

      - `ServiceAccountActor object`

        - `type: optional "service_account_actor"`

          default: service_account_actor

        - `ip_address: string`

        - `service_account_id: string`

        - `user_agent: string`

      - `ScimDirectorySyncActor object`

        - `type: optional "scim_directory_sync_actor"`

          default: scim_directory_sync_actor

        - `directory_id: string`

        - `workos_event_id: string`

        - `idp_connection_type: optional string or null`

      - `FederatedIdentityActor object`

        A federated external workload authenticated via a verified OIDC token.

        Carries the verified issuer, subject, and audience claims from the
        presented JWT.

        - `type: optional "federated_identity_actor"`

          default: federated_identity_actor

        - `issuer: string`

        - `subject: string`

        - `audience: optional array of string`

        - `ip_address: optional string or null`

        - `user_agent: optional string or null`

      - `FederatedActor object`

        An external identity asserted by a trusted provider — a cloud-provider
        gateway or a customer-registered federation issuer — acting without an
        Anthropic-provisioned account or service account.

        - `type: optional "federated_actor"`

          default: federated_actor

        - `provider: Aws or Azure or Gcp or Oidc`

          - `Aws object`

            Asserting party: the AWS account the organization is bound to.

            - `type: optional "aws"`

              default: aws

            - `account_id: string`

            - `signed_principal: string`

              The AWS-signed ARN of the IAM principal that requested the token.

          - `Azure object`

            Asserting party: the Azure subscription the organization is bound to.

            - `type: optional "azure"`

              default: azure

            - `subscription_id: string`

          - `Gcp object`

            Asserting party: the GCP project the organization is bound to.

            - `type: optional "gcp"`

              default: gcp

            - `project_number: string`

          - `Oidc object`

            Asserting party: a customer-registered OIDC federation issuer.

            - `type: optional "oidc"`

              default: oidc

            - `issuer: optional string or null`

              The federation issuer's URL. Null when the presented credential failed verification.

        - `ip_address: optional string or null`

        - `subject: optional string or null`

          The provider's verified identifier for the caller; its form depends on the provider.

        - `user_agent: optional string or null`

      - `AttestedDeviceActor object`

        An attested mobile device authenticated via Apple App Attest.

        - `type: optional "attested_device_actor"`

          default: attested_device_actor

        - `external_client_id: string`

        - `kid_hash: string`

        - `ip_address: optional string or null`

        - `user_agent: optional string or null`

    - `file_id: string`

      The tagged ID of the uploaded file

    - `id: optional string`

      Unique identifier for the activity e.g. 'activity_abcd1234'

    - `created_at: optional string`

      When this activity occurred.

      format: date-time

    - `organization_id: optional string or null`

      Organization ID this activity is associated with

    - `organization_uuid: optional string or null`

      Organization UUID where the activity occurred. Null when the activity is not tied to an organization (for example, login and logout events or calls to the Compliance API).

    - `session_id: optional string or null`

      The tagged session ID (agent-api only)

  - `PlatformGoogleManagedProjectDataControlsUpdated object`

    The Google-managed data controls of a Google Cloud project were updated.

    - `type: optional "platform_google_managed_project_data_controls_updated"`

      default: platform_google_managed_project_data_controls_updated

    - `actor: APIActor or UserActor or UnauthenticatedUserActor or 9 more`

      - `APIActor object`

        - `type: optional "api_actor"`

          default: api_actor

        - `api_key_id: string`

        - `ip_address: string`

        - `user_agent: string`

      - `UserActor object`

        - `type: optional "user_actor"`

          default: user_actor

        - `email_address: string`

          format: email

        - `ip_address: string`

        - `user_agent: string`

        - `user_id: string`

      - `UnauthenticatedUserActor object`

        - `type: optional "unauthenticated_user_actor"`

          default: unauthenticated_user_actor

        - `ip_address: string`

        - `user_agent: string`

        - `unauthenticated_email_address: optional string or null`

          format: email

      - `AnthropicActor object`

        - `type: optional "anthropic_actor"`

          default: anthropic_actor

        - `email_address: optional string or null`

          format: email

      - `SystemActor object`

        Automated background processing performed by Anthropic systems, acting
        without a user or customer credential.

        - `type: optional "system_actor"`

          default: system_actor

        - `service: optional string or null`

          Name of the automated process that performed the action, when known.

      - `AgentActor object`

        An agent acting under its own identity rather than a user's.

        - `type: optional "agent_actor"`

          default: agent_actor

        - `agent_id: string`

          The agent's ID, such as "cagt_01HX...".

      - `AdminAPIKeyActor object`

        - `type: optional "admin_api_key_actor"`

          default: admin_api_key_actor

        - `admin_api_key_id: string`

        - `ip_address: string`

        - `user_agent: string`

      - `ServiceAccountActor object`

        - `type: optional "service_account_actor"`

          default: service_account_actor

        - `ip_address: string`

        - `service_account_id: string`

        - `user_agent: string`

      - `ScimDirectorySyncActor object`

        - `type: optional "scim_directory_sync_actor"`

          default: scim_directory_sync_actor

        - `directory_id: string`

        - `workos_event_id: string`

        - `idp_connection_type: optional string or null`

      - `FederatedIdentityActor object`

        A federated external workload authenticated via a verified OIDC token.

        Carries the verified issuer, subject, and audience claims from the
        presented JWT.

        - `type: optional "federated_identity_actor"`

          default: federated_identity_actor

        - `issuer: string`

        - `subject: string`

        - `audience: optional array of string`

        - `ip_address: optional string or null`

        - `user_agent: optional string or null`

      - `FederatedActor object`

        An external identity asserted by a trusted provider — a cloud-provider
        gateway or a customer-registered federation issuer — acting without an
        Anthropic-provisioned account or service account.

        - `type: optional "federated_actor"`

          default: federated_actor

        - `provider: Aws or Azure or Gcp or Oidc`

          - `Aws object`

            Asserting party: the AWS account the organization is bound to.

            - `type: optional "aws"`

              default: aws

            - `account_id: string`

            - `signed_principal: string`

              The AWS-signed ARN of the IAM principal that requested the token.

          - `Azure object`

            Asserting party: the Azure subscription the organization is bound to.

            - `type: optional "azure"`

              default: azure

            - `subscription_id: string`

          - `Gcp object`

            Asserting party: the GCP project the organization is bound to.

            - `type: optional "gcp"`

              default: gcp

            - `project_number: string`

          - `Oidc object`

            Asserting party: a customer-registered OIDC federation issuer.

            - `type: optional "oidc"`

              default: oidc

            - `issuer: optional string or null`

              The federation issuer's URL. Null when the presented credential failed verification.

        - `ip_address: optional string or null`

        - `subject: optional string or null`

          The provider's verified identifier for the caller; its form depends on the provider.

        - `user_agent: optional string or null`

      - `AttestedDeviceActor object`

        An attested mobile device authenticated via Apple App Attest.

        - `type: optional "attested_device_actor"`

          default: attested_device_actor

        - `external_client_id: string`

        - `kid_hash: string`

        - `ip_address: optional string or null`

        - `user_agent: optional string or null`

    - `gcp_project_number: string`

      Number of the Google Cloud project whose data controls were updated

    - `id: optional string`

      Unique identifier for the activity e.g. 'activity_abcd1234'

    - `created_at: optional string`

      When this activity occurred.

      format: date-time

    - `organization_id: optional string or null`

      Organization ID this activity is associated with

    - `organization_uuid: optional string or null`

      Organization UUID where the activity occurred. Null when the activity is not tied to an organization (for example, login and logout events or calls to the Compliance API).

    - `updates: optional array of object`

      The changes applied in this update

      - `type: "cmek_external_key_id" or "storage_bucket" or "unspecified"`

        The setting that changed

        - `"cmek_external_key_id"`

          The customer-managed encryption key configured for the region changed. `previous_value` and `current_value` are the IDs of the old and new External Keys.

        - `"storage_bucket"`

          The Cloud Storage bucket configured for the region changed. `previous_value` and `current_value` are the numbers of the Google Cloud projects that hold the old and new buckets, and are equal when both buckets are in one project.

        - `"unspecified"`

          Not used. No activity is recorded with this value.

      - `region: string`

        Region code the setting applies to, for example `us`

      - `current_value: optional string or null`

        Setting value immediately after this change; absent when the region has no value

      - `previous_value: optional string or null`

        Setting value immediately before this change; absent when the region had no value

  - `PlatformMemoryCreated object`

    An agent memory document was created.

    - `type: optional "platform_memory_created"`

      default: platform_memory_created

    - `actor: APIActor or UserActor or UnauthenticatedUserActor or 9 more`

      - `APIActor object`

        - `type: optional "api_actor"`

          default: api_actor

        - `api_key_id: string`

        - `ip_address: string`

        - `user_agent: string`

      - `UserActor object`

        - `type: optional "user_actor"`

          default: user_actor

        - `email_address: string`

          format: email

        - `ip_address: string`

        - `user_agent: string`

        - `user_id: string`

      - `UnauthenticatedUserActor object`

        - `type: optional "unauthenticated_user_actor"`

          default: unauthenticated_user_actor

        - `ip_address: string`

        - `user_agent: string`

        - `unauthenticated_email_address: optional string or null`

          format: email

      - `AnthropicActor object`

        - `type: optional "anthropic_actor"`

          default: anthropic_actor

        - `email_address: optional string or null`

          format: email

      - `SystemActor object`

        Automated background processing performed by Anthropic systems, acting
        without a user or customer credential.

        - `type: optional "system_actor"`

          default: system_actor

        - `service: optional string or null`

          Name of the automated process that performed the action, when known.

      - `AgentActor object`

        An agent acting under its own identity rather than a user's.

        - `type: optional "agent_actor"`

          default: agent_actor

        - `agent_id: string`

          The agent's ID, such as "cagt_01HX...".

      - `AdminAPIKeyActor object`

        - `type: optional "admin_api_key_actor"`

          default: admin_api_key_actor

        - `admin_api_key_id: string`

        - `ip_address: string`

        - `user_agent: string`

      - `ServiceAccountActor object`

        - `type: optional "service_account_actor"`

          default: service_account_actor

        - `ip_address: string`

        - `service_account_id: string`

        - `user_agent: string`

      - `ScimDirectorySyncActor object`

        - `type: optional "scim_directory_sync_actor"`

          default: scim_directory_sync_actor

        - `directory_id: string`

        - `workos_event_id: string`

        - `idp_connection_type: optional string or null`

      - `FederatedIdentityActor object`

        A federated external workload authenticated via a verified OIDC token.

        Carries the verified issuer, subject, and audience claims from the
        presented JWT.

        - `type: optional "federated_identity_actor"`

          default: federated_identity_actor

        - `issuer: string`

        - `subject: string`

        - `audience: optional array of string`

        - `ip_address: optional string or null`

        - `user_agent: optional string or null`

      - `FederatedActor object`

        An external identity asserted by a trusted provider — a cloud-provider
        gateway or a customer-registered federation issuer — acting without an
        Anthropic-provisioned account or service account.

        - `type: optional "federated_actor"`

          default: federated_actor

        - `provider: Aws or Azure or Gcp or Oidc`

          - `Aws object`

            Asserting party: the AWS account the organization is bound to.

            - `type: optional "aws"`

              default: aws

            - `account_id: string`

            - `signed_principal: string`

              The AWS-signed ARN of the IAM principal that requested the token.

          - `Azure object`

            Asserting party: the Azure subscription the organization is bound to.

            - `type: optional "azure"`

              default: azure

            - `subscription_id: string`

          - `Gcp object`

            Asserting party: the GCP project the organization is bound to.

            - `type: optional "gcp"`

              default: gcp

            - `project_number: string`

          - `Oidc object`

            Asserting party: a customer-registered OIDC federation issuer.

            - `type: optional "oidc"`

              default: oidc

            - `issuer: optional string or null`

              The federation issuer's URL. Null when the presented credential failed verification.

        - `ip_address: optional string or null`

        - `subject: optional string or null`

          The provider's verified identifier for the caller; its form depends on the provider.

        - `user_agent: optional string or null`

      - `AttestedDeviceActor object`

        An attested mobile device authenticated via Apple App Attest.

        - `type: optional "attested_device_actor"`

          default: attested_device_actor

        - `external_client_id: string`

        - `kid_hash: string`

        - `ip_address: optional string or null`

        - `user_agent: optional string or null`

    - `memory_id: string`

      Tagged memory ID, e.g. "mem_01HX...".

    - `memory_store_id: string`

      Tagged ID of the memory store the memory belongs to, e.g. "memstore_01HX...".

    - `id: optional string`

      Unique identifier for the activity e.g. 'activity_abcd1234'

    - `created_at: optional string`

      When this activity occurred.

      format: date-time

    - `memory_version_id: optional string or null`

      Tagged ID of the memory version produced by this change, e.g. "memver_01HX...". Links this event to the version history.

    - `organization_id: optional string or null`

      Organization ID this activity is associated with

    - `organization_uuid: optional string or null`

      Organization UUID where the activity occurred. Null when the activity is not tied to an organization (for example, login and logout events or calls to the Compliance API).

    - `workspace_id: optional string or null`

      Tagged ID of the workspace the request was scoped to, e.g. "wrkspc_01HX...". For organization-scoped credentials this is the organization's default workspace. May differ from the workspace the store was created in when the store is account-scoped.

  - `PlatformMemoryDeleted object`

    An agent memory document was deleted.

    - `type: optional "platform_memory_deleted"`

      default: platform_memory_deleted

    - `actor: APIActor or UserActor or UnauthenticatedUserActor or 9 more`

      - `APIActor object`

        - `type: optional "api_actor"`

          default: api_actor

        - `api_key_id: string`

        - `ip_address: string`

        - `user_agent: string`

      - `UserActor object`

        - `type: optional "user_actor"`

          default: user_actor

        - `email_address: string`

          format: email

        - `ip_address: string`

        - `user_agent: string`

        - `user_id: string`

      - `UnauthenticatedUserActor object`

        - `type: optional "unauthenticated_user_actor"`

          default: unauthenticated_user_actor

        - `ip_address: string`

        - `user_agent: string`

        - `unauthenticated_email_address: optional string or null`

          format: email

      - `AnthropicActor object`

        - `type: optional "anthropic_actor"`

          default: anthropic_actor

        - `email_address: optional string or null`

          format: email

      - `SystemActor object`

        Automated background processing performed by Anthropic systems, acting
        without a user or customer credential.

        - `type: optional "system_actor"`

          default: system_actor

        - `service: optional string or null`

          Name of the automated process that performed the action, when known.

      - `AgentActor object`

        An agent acting under its own identity rather than a user's.

        - `type: optional "agent_actor"`

          default: agent_actor

        - `agent_id: string`

          The agent's ID, such as "cagt_01HX...".

      - `AdminAPIKeyActor object`

        - `type: optional "admin_api_key_actor"`

          default: admin_api_key_actor

        - `admin_api_key_id: string`

        - `ip_address: string`

        - `user_agent: string`

      - `ServiceAccountActor object`

        - `type: optional "service_account_actor"`

          default: service_account_actor

        - `ip_address: string`

        - `service_account_id: string`

        - `user_agent: string`

      - `ScimDirectorySyncActor object`

        - `type: optional "scim_directory_sync_actor"`

          default: scim_directory_sync_actor

        - `directory_id: string`

        - `workos_event_id: string`

        - `idp_connection_type: optional string or null`

      - `FederatedIdentityActor object`

        A federated external workload authenticated via a verified OIDC token.

        Carries the verified issuer, subject, and audience claims from the
        presented JWT.

        - `type: optional "federated_identity_actor"`

          default: federated_identity_actor

        - `issuer: string`

        - `subject: string`

        - `audience: optional array of string`

        - `ip_address: optional string or null`

        - `user_agent: optional string or null`

      - `FederatedActor object`

        An external identity asserted by a trusted provider — a cloud-provider
        gateway or a customer-registered federation issuer — acting without an
        Anthropic-provisioned account or service account.

        - `type: optional "federated_actor"`

          default: federated_actor

        - `provider: Aws or Azure or Gcp or Oidc`

          - `Aws object`

            Asserting party: the AWS account the organization is bound to.

            - `type: optional "aws"`

              default: aws

            - `account_id: string`

            - `signed_principal: string`

              The AWS-signed ARN of the IAM principal that requested the token.

          - `Azure object`

            Asserting party: the Azure subscription the organization is bound to.

            - `type: optional "azure"`

              default: azure

            - `subscription_id: string`

          - `Gcp object`

            Asserting party: the GCP project the organization is bound to.

            - `type: optional "gcp"`

              default: gcp

            - `project_number: string`

          - `Oidc object`

            Asserting party: a customer-registered OIDC federation issuer.

            - `type: optional "oidc"`

              default: oidc

            - `issuer: optional string or null`

              The federation issuer's URL. Null when the presented credential failed verification.

        - `ip_address: optional string or null`

        - `subject: optional string or null`

          The provider's verified identifier for the caller; its form depends on the provider.

        - `user_agent: optional string or null`

      - `AttestedDeviceActor object`

        An attested mobile device authenticated via Apple App Attest.

        - `type: optional "attested_device_actor"`

          default: attested_device_actor

        - `external_client_id: string`

        - `kid_hash: string`

        - `ip_address: optional string or null`

        - `user_agent: optional string or null`

    - `memory_id: string`

      Tagged memory ID, e.g. "mem_01HX...".

    - `memory_store_id: string`

      Tagged ID of the memory store the memory belongs to, e.g. "memstore_01HX...".

    - `id: optional string`

      Unique identifier for the activity e.g. 'activity_abcd1234'

    - `created_at: optional string`

      When this activity occurred.

      format: date-time

    - `memory_version_id: optional string or null`

      Tagged ID of the memory version produced by this change — the deletion tombstone, e.g. "memver_01HX...". Links this event to the version history.

    - `organization_id: optional string or null`

      Organization ID this activity is associated with

    - `organization_uuid: optional string or null`

      Organization UUID where the activity occurred. Null when the activity is not tied to an organization (for example, login and logout events or calls to the Compliance API).

    - `workspace_id: optional string or null`

      Tagged ID of the workspace the request was scoped to, e.g. "wrkspc_01HX...". For organization-scoped credentials this is the organization's default workspace. May differ from the workspace the store was created in when the store is account-scoped.

  - `PlatformMemoryStoreArchived object`

    An agent memory store was archived. Archived stores reject new memory writes and cannot be attached to new sessions; deletion and redaction remain permitted for privacy scrubbing.

    - `type: optional "platform_memory_store_archived"`

      default: platform_memory_store_archived

    - `actor: APIActor or UserActor or UnauthenticatedUserActor or 9 more`

      - `APIActor object`

        - `type: optional "api_actor"`

          default: api_actor

        - `api_key_id: string`

        - `ip_address: string`

        - `user_agent: string`

      - `UserActor object`

        - `type: optional "user_actor"`

          default: user_actor

        - `email_address: string`

          format: email

        - `ip_address: string`

        - `user_agent: string`

        - `user_id: string`

      - `UnauthenticatedUserActor object`

        - `type: optional "unauthenticated_user_actor"`

          default: unauthenticated_user_actor

        - `ip_address: string`

        - `user_agent: string`

        - `unauthenticated_email_address: optional string or null`

          format: email

      - `AnthropicActor object`

        - `type: optional "anthropic_actor"`

          default: anthropic_actor

        - `email_address: optional string or null`

          format: email

      - `SystemActor object`

        Automated background processing performed by Anthropic systems, acting
        without a user or customer credential.

        - `type: optional "system_actor"`

          default: system_actor

        - `service: optional string or null`

          Name of the automated process that performed the action, when known.

      - `AgentActor object`

        An agent acting under its own identity rather than a user's.

        - `type: optional "agent_actor"`

          default: agent_actor

        - `agent_id: string`

          The agent's ID, such as "cagt_01HX...".

      - `AdminAPIKeyActor object`

        - `type: optional "admin_api_key_actor"`

          default: admin_api_key_actor

        - `admin_api_key_id: string`

        - `ip_address: string`

        - `user_agent: string`

      - `ServiceAccountActor object`

        - `type: optional "service_account_actor"`

          default: service_account_actor

        - `ip_address: string`

        - `service_account_id: string`

        - `user_agent: string`

      - `ScimDirectorySyncActor object`

        - `type: optional "scim_directory_sync_actor"`

          default: scim_directory_sync_actor

        - `directory_id: string`

        - `workos_event_id: string`

        - `idp_connection_type: optional string or null`

      - `FederatedIdentityActor object`

        A federated external workload authenticated via a verified OIDC token.

        Carries the verified issuer, subject, and audience claims from the
        presented JWT.

        - `type: optional "federated_identity_actor"`

          default: federated_identity_actor

        - `issuer: string`

        - `subject: string`

        - `audience: optional array of string`

        - `ip_address: optional string or null`

        - `user_agent: optional string or null`

      - `FederatedActor object`

        An external identity asserted by a trusted provider — a cloud-provider
        gateway or a customer-registered federation issuer — acting without an
        Anthropic-provisioned account or service account.

        - `type: optional "federated_actor"`

          default: federated_actor

        - `provider: Aws or Azure or Gcp or Oidc`

          - `Aws object`

            Asserting party: the AWS account the organization is bound to.

            - `type: optional "aws"`

              default: aws

            - `account_id: string`

            - `signed_principal: string`

              The AWS-signed ARN of the IAM principal that requested the token.

          - `Azure object`

            Asserting party: the Azure subscription the organization is bound to.

            - `type: optional "azure"`

              default: azure

            - `subscription_id: string`

          - `Gcp object`

            Asserting party: the GCP project the organization is bound to.

            - `type: optional "gcp"`

              default: gcp

            - `project_number: string`

          - `Oidc object`

            Asserting party: a customer-registered OIDC federation issuer.

            - `type: optional "oidc"`

              default: oidc

            - `issuer: optional string or null`

              The federation issuer's URL. Null when the presented credential failed verification.

        - `ip_address: optional string or null`

        - `subject: optional string or null`

          The provider's verified identifier for the caller; its form depends on the provider.

        - `user_agent: optional string or null`

      - `AttestedDeviceActor object`

        An attested mobile device authenticated via Apple App Attest.

        - `type: optional "attested_device_actor"`

          default: attested_device_actor

        - `external_client_id: string`

        - `kid_hash: string`

        - `ip_address: optional string or null`

        - `user_agent: optional string or null`

    - `memory_store_id: string`

      Tagged memory store ID, e.g. "memstore_01HX...".

    - `id: optional string`

      Unique identifier for the activity e.g. 'activity_abcd1234'

    - `created_at: optional string`

      When this activity occurred.

      format: date-time

    - `organization_id: optional string or null`

      Organization ID this activity is associated with

    - `organization_uuid: optional string or null`

      Organization UUID where the activity occurred. Null when the activity is not tied to an organization (for example, login and logout events or calls to the Compliance API).

    - `workspace_id: optional string or null`

      Tagged ID of the workspace the request was scoped to, e.g. "wrkspc_01HX...". For organization-scoped credentials this is the organization's default workspace. May differ from the workspace the store was created in when the store is account-scoped.

  - `PlatformMemoryStoreCreated object`

    An agent memory store was created.

    - `type: optional "platform_memory_store_created"`

      default: platform_memory_store_created

    - `actor: APIActor or UserActor or UnauthenticatedUserActor or 9 more`

      - `APIActor object`

        - `type: optional "api_actor"`

          default: api_actor

        - `api_key_id: string`

        - `ip_address: string`

        - `user_agent: string`

      - `UserActor object`

        - `type: optional "user_actor"`

          default: user_actor

        - `email_address: string`

          format: email

        - `ip_address: string`

        - `user_agent: string`

        - `user_id: string`

      - `UnauthenticatedUserActor object`

        - `type: optional "unauthenticated_user_actor"`

          default: unauthenticated_user_actor

        - `ip_address: string`

        - `user_agent: string`

        - `unauthenticated_email_address: optional string or null`

          format: email

      - `AnthropicActor object`

        - `type: optional "anthropic_actor"`

          default: anthropic_actor

        - `email_address: optional string or null`

          format: email

      - `SystemActor object`

        Automated background processing performed by Anthropic systems, acting
        without a user or customer credential.

        - `type: optional "system_actor"`

          default: system_actor

        - `service: optional string or null`

          Name of the automated process that performed the action, when known.

      - `AgentActor object`

        An agent acting under its own identity rather than a user's.

        - `type: optional "agent_actor"`

          default: agent_actor

        - `agent_id: string`

          The agent's ID, such as "cagt_01HX...".

      - `AdminAPIKeyActor object`

        - `type: optional "admin_api_key_actor"`

          default: admin_api_key_actor

        - `admin_api_key_id: string`

        - `ip_address: string`

        - `user_agent: string`

      - `ServiceAccountActor object`

        - `type: optional "service_account_actor"`

          default: service_account_actor

        - `ip_address: string`

        - `service_account_id: string`

        - `user_agent: string`

      - `ScimDirectorySyncActor object`

        - `type: optional "scim_directory_sync_actor"`

          default: scim_directory_sync_actor

        - `directory_id: string`

        - `workos_event_id: string`

        - `idp_connection_type: optional string or null`

      - `FederatedIdentityActor object`

        A federated external workload authenticated via a verified OIDC token.

        Carries the verified issuer, subject, and audience claims from the
        presented JWT.

        - `type: optional "federated_identity_actor"`

          default: federated_identity_actor

        - `issuer: string`

        - `subject: string`

        - `audience: optional array of string`

        - `ip_address: optional string or null`

        - `user_agent: optional string or null`

      - `FederatedActor object`

        An external identity asserted by a trusted provider — a cloud-provider
        gateway or a customer-registered federation issuer — acting without an
        Anthropic-provisioned account or service account.

        - `type: optional "federated_actor"`

          default: federated_actor

        - `provider: Aws or Azure or Gcp or Oidc`

          - `Aws object`

            Asserting party: the AWS account the organization is bound to.

            - `type: optional "aws"`

              default: aws

            - `account_id: string`

            - `signed_principal: string`

              The AWS-signed ARN of the IAM principal that requested the token.

          - `Azure object`

            Asserting party: the Azure subscription the organization is bound to.

            - `type: optional "azure"`

              default: azure

            - `subscription_id: string`

          - `Gcp object`

            Asserting party: the GCP project the organization is bound to.

            - `type: optional "gcp"`

              default: gcp

            - `project_number: string`

          - `Oidc object`

            Asserting party: a customer-registered OIDC federation issuer.

            - `type: optional "oidc"`

              default: oidc

            - `issuer: optional string or null`

              The federation issuer's URL. Null when the presented credential failed verification.

        - `ip_address: optional string or null`

        - `subject: optional string or null`

          The provider's verified identifier for the caller; its form depends on the provider.

        - `user_agent: optional string or null`

      - `AttestedDeviceActor object`

        An attested mobile device authenticated via Apple App Attest.

        - `type: optional "attested_device_actor"`

          default: attested_device_actor

        - `external_client_id: string`

        - `kid_hash: string`

        - `ip_address: optional string or null`

        - `user_agent: optional string or null`

    - `memory_store_id: string`

      Tagged memory store ID, e.g. "memstore_01HX...".

    - `id: optional string`

      Unique identifier for the activity e.g. 'activity_abcd1234'

    - `created_at: optional string`

      When this activity occurred.

      format: date-time

    - `organization_id: optional string or null`

      Organization ID this activity is associated with

    - `organization_uuid: optional string or null`

      Organization UUID where the activity occurred. Null when the activity is not tied to an organization (for example, login and logout events or calls to the Compliance API).

    - `workspace_id: optional string or null`

      Tagged ID of the workspace the request was scoped to, e.g. "wrkspc_01HX...". For organization-scoped credentials this is the organization's default workspace. May differ from the workspace the store was created in when the store is account-scoped.

  - `PlatformMemoryStoreDeleted object`

    An agent memory store was deleted. Memory content removal may complete asynchronously for very large stores.

    - `type: optional "platform_memory_store_deleted"`

      default: platform_memory_store_deleted

    - `actor: APIActor or UserActor or UnauthenticatedUserActor or 9 more`

      - `APIActor object`

        - `type: optional "api_actor"`

          default: api_actor

        - `api_key_id: string`

        - `ip_address: string`

        - `user_agent: string`

      - `UserActor object`

        - `type: optional "user_actor"`

          default: user_actor

        - `email_address: string`

          format: email

        - `ip_address: string`

        - `user_agent: string`

        - `user_id: string`

      - `UnauthenticatedUserActor object`

        - `type: optional "unauthenticated_user_actor"`

          default: unauthenticated_user_actor

        - `ip_address: string`

        - `user_agent: string`

        - `unauthenticated_email_address: optional string or null`

          format: email

      - `AnthropicActor object`

        - `type: optional "anthropic_actor"`

          default: anthropic_actor

        - `email_address: optional string or null`

          format: email

      - `SystemActor object`

        Automated background processing performed by Anthropic systems, acting
        without a user or customer credential.

        - `type: optional "system_actor"`

          default: system_actor

        - `service: optional string or null`

          Name of the automated process that performed the action, when known.

      - `AgentActor object`

        An agent acting under its own identity rather than a user's.

        - `type: optional "agent_actor"`

          default: agent_actor

        - `agent_id: string`

          The agent's ID, such as "cagt_01HX...".

      - `AdminAPIKeyActor object`

        - `type: optional "admin_api_key_actor"`

          default: admin_api_key_actor

        - `admin_api_key_id: string`

        - `ip_address: string`

        - `user_agent: string`

      - `ServiceAccountActor object`

        - `type: optional "service_account_actor"`

          default: service_account_actor

        - `ip_address: string`

        - `service_account_id: string`

        - `user_agent: string`

      - `ScimDirectorySyncActor object`

        - `type: optional "scim_directory_sync_actor"`

          default: scim_directory_sync_actor

        - `directory_id: string`

        - `workos_event_id: string`

        - `idp_connection_type: optional string or null`

      - `FederatedIdentityActor object`

        A federated external workload authenticated via a verified OIDC token.

        Carries the verified issuer, subject, and audience claims from the
        presented JWT.

        - `type: optional "federated_identity_actor"`

          default: federated_identity_actor

        - `issuer: string`

        - `subject: string`

        - `audience: optional array of string`

        - `ip_address: optional string or null`

        - `user_agent: optional string or null`

      - `FederatedActor object`

        An external identity asserted by a trusted provider — a cloud-provider
        gateway or a customer-registered federation issuer — acting without an
        Anthropic-provisioned account or service account.

        - `type: optional "federated_actor"`

          default: federated_actor

        - `provider: Aws or Azure or Gcp or Oidc`

          - `Aws object`

            Asserting party: the AWS account the organization is bound to.

            - `type: optional "aws"`

              default: aws

            - `account_id: string`

            - `signed_principal: string`

              The AWS-signed ARN of the IAM principal that requested the token.

          - `Azure object`

            Asserting party: the Azure subscription the organization is bound to.

            - `type: optional "azure"`

              default: azure

            - `subscription_id: string`

          - `Gcp object`

            Asserting party: the GCP project the organization is bound to.

            - `type: optional "gcp"`

              default: gcp

            - `project_number: string`

          - `Oidc object`

            Asserting party: a customer-registered OIDC federation issuer.

            - `type: optional "oidc"`

              default: oidc

            - `issuer: optional string or null`

              The federation issuer's URL. Null when the presented credential failed verification.

        - `ip_address: optional string or null`

        - `subject: optional string or null`

          The provider's verified identifier for the caller; its form depends on the provider.

        - `user_agent: optional string or null`

      - `AttestedDeviceActor object`

        An attested mobile device authenticated via Apple App Attest.

        - `type: optional "attested_device_actor"`

          default: attested_device_actor

        - `external_client_id: string`

        - `kid_hash: string`

        - `ip_address: optional string or null`

        - `user_agent: optional string or null`

    - `memory_store_id: string`

      Tagged memory store ID, e.g. "memstore_01HX...".

    - `id: optional string`

      Unique identifier for the activity e.g. 'activity_abcd1234'

    - `created_at: optional string`

      When this activity occurred.

      format: date-time

    - `organization_id: optional string or null`

      Organization ID this activity is associated with

    - `organization_uuid: optional string or null`

      Organization UUID where the activity occurred. Null when the activity is not tied to an organization (for example, login and logout events or calls to the Compliance API).

    - `workspace_id: optional string or null`

      Tagged ID of the workspace the request was scoped to, e.g. "wrkspc_01HX...". For organization-scoped credentials this is the organization's default workspace. May differ from the workspace the store was created in when the store is account-scoped.

  - `PlatformMemoryStoreUpdated object`

    An agent memory store's name, description, or metadata was updated.

    - `type: optional "platform_memory_store_updated"`

      default: platform_memory_store_updated

    - `actor: APIActor or UserActor or UnauthenticatedUserActor or 9 more`

      - `APIActor object`

        - `type: optional "api_actor"`

          default: api_actor

        - `api_key_id: string`

        - `ip_address: string`

        - `user_agent: string`

      - `UserActor object`

        - `type: optional "user_actor"`

          default: user_actor

        - `email_address: string`

          format: email

        - `ip_address: string`

        - `user_agent: string`

        - `user_id: string`

      - `UnauthenticatedUserActor object`

        - `type: optional "unauthenticated_user_actor"`

          default: unauthenticated_user_actor

        - `ip_address: string`

        - `user_agent: string`

        - `unauthenticated_email_address: optional string or null`

          format: email

      - `AnthropicActor object`

        - `type: optional "anthropic_actor"`

          default: anthropic_actor

        - `email_address: optional string or null`

          format: email

      - `SystemActor object`

        Automated background processing performed by Anthropic systems, acting
        without a user or customer credential.

        - `type: optional "system_actor"`

          default: system_actor

        - `service: optional string or null`

          Name of the automated process that performed the action, when known.

      - `AgentActor object`

        An agent acting under its own identity rather than a user's.

        - `type: optional "agent_actor"`

          default: agent_actor

        - `agent_id: string`

          The agent's ID, such as "cagt_01HX...".

      - `AdminAPIKeyActor object`

        - `type: optional "admin_api_key_actor"`

          default: admin_api_key_actor

        - `admin_api_key_id: string`

        - `ip_address: string`

        - `user_agent: string`

      - `ServiceAccountActor object`

        - `type: optional "service_account_actor"`

          default: service_account_actor

        - `ip_address: string`

        - `service_account_id: string`

        - `user_agent: string`

      - `ScimDirectorySyncActor object`

        - `type: optional "scim_directory_sync_actor"`

          default: scim_directory_sync_actor

        - `directory_id: string`

        - `workos_event_id: string`

        - `idp_connection_type: optional string or null`

      - `FederatedIdentityActor object`

        A federated external workload authenticated via a verified OIDC token.

        Carries the verified issuer, subject, and audience claims from the
        presented JWT.

        - `type: optional "federated_identity_actor"`

          default: federated_identity_actor

        - `issuer: string`

        - `subject: string`

        - `audience: optional array of string`

        - `ip_address: optional string or null`

        - `user_agent: optional string or null`

      - `FederatedActor object`

        An external identity asserted by a trusted provider — a cloud-provider
        gateway or a customer-registered federation issuer — acting without an
        Anthropic-provisioned account or service account.

        - `type: optional "federated_actor"`

          default: federated_actor

        - `provider: Aws or Azure or Gcp or Oidc`

          - `Aws object`

            Asserting party: the AWS account the organization is bound to.

            - `type: optional "aws"`

              default: aws

            - `account_id: string`

            - `signed_principal: string`

              The AWS-signed ARN of the IAM principal that requested the token.

          - `Azure object`

            Asserting party: the Azure subscription the organization is bound to.

            - `type: optional "azure"`

              default: azure

            - `subscription_id: string`

          - `Gcp object`

            Asserting party: the GCP project the organization is bound to.

            - `type: optional "gcp"`

              default: gcp

            - `project_number: string`

          - `Oidc object`

            Asserting party: a customer-registered OIDC federation issuer.

            - `type: optional "oidc"`

              default: oidc

            - `issuer: optional string or null`

              The federation issuer's URL. Null when the presented credential failed verification.

        - `ip_address: optional string or null`

        - `subject: optional string or null`

          The provider's verified identifier for the caller; its form depends on the provider.

        - `user_agent: optional string or null`

      - `AttestedDeviceActor object`

        An attested mobile device authenticated via Apple App Attest.

        - `type: optional "attested_device_actor"`

          default: attested_device_actor

        - `external_client_id: string`

        - `kid_hash: string`

        - `ip_address: optional string or null`

        - `user_agent: optional string or null`

    - `memory_store_id: string`

      Tagged memory store ID, e.g. "memstore_01HX...".

    - `id: optional string`

      Unique identifier for the activity e.g. 'activity_abcd1234'

    - `created_at: optional string`

      When this activity occurred.

      format: date-time

    - `organization_id: optional string or null`

      Organization ID this activity is associated with

    - `organization_uuid: optional string or null`

      Organization UUID where the activity occurred. Null when the activity is not tied to an organization (for example, login and logout events or calls to the Compliance API).

    - `workspace_id: optional string or null`

      Tagged ID of the workspace the request was scoped to, e.g. "wrkspc_01HX...". For organization-scoped credentials this is the organization's default workspace. May differ from the workspace the store was created in when the store is account-scoped.

  - `PlatformMemoryUpdated object`

    An agent memory document's content or path was updated.

    - `type: optional "platform_memory_updated"`

      default: platform_memory_updated

    - `actor: APIActor or UserActor or UnauthenticatedUserActor or 9 more`

      - `APIActor object`

        - `type: optional "api_actor"`

          default: api_actor

        - `api_key_id: string`

        - `ip_address: string`

        - `user_agent: string`

      - `UserActor object`

        - `type: optional "user_actor"`

          default: user_actor

        - `email_address: string`

          format: email

        - `ip_address: string`

        - `user_agent: string`

        - `user_id: string`

      - `UnauthenticatedUserActor object`

        - `type: optional "unauthenticated_user_actor"`

          default: unauthenticated_user_actor

        - `ip_address: string`

        - `user_agent: string`

        - `unauthenticated_email_address: optional string or null`

          format: email

      - `AnthropicActor object`

        - `type: optional "anthropic_actor"`

          default: anthropic_actor

        - `email_address: optional string or null`

          format: email

      - `SystemActor object`

        Automated background processing performed by Anthropic systems, acting
        without a user or customer credential.

        - `type: optional "system_actor"`

          default: system_actor

        - `service: optional string or null`

          Name of the automated process that performed the action, when known.

      - `AgentActor object`

        An agent acting under its own identity rather than a user's.

        - `type: optional "agent_actor"`

          default: agent_actor

        - `agent_id: string`

          The agent's ID, such as "cagt_01HX...".

      - `AdminAPIKeyActor object`

        - `type: optional "admin_api_key_actor"`

          default: admin_api_key_actor

        - `admin_api_key_id: string`

        - `ip_address: string`

        - `user_agent: string`

      - `ServiceAccountActor object`

        - `type: optional "service_account_actor"`

          default: service_account_actor

        - `ip_address: string`

        - `service_account_id: string`

        - `user_agent: string`

      - `ScimDirectorySyncActor object`

        - `type: optional "scim_directory_sync_actor"`

          default: scim_directory_sync_actor

        - `directory_id: string`

        - `workos_event_id: string`

        - `idp_connection_type: optional string or null`

      - `FederatedIdentityActor object`

        A federated external workload authenticated via a verified OIDC token.

        Carries the verified issuer, subject, and audience claims from the
        presented JWT.

        - `type: optional "federated_identity_actor"`

          default: federated_identity_actor

        - `issuer: string`

        - `subject: string`

        - `audience: optional array of string`

        - `ip_address: optional string or null`

        - `user_agent: optional string or null`

      - `FederatedActor object`

        An external identity asserted by a trusted provider — a cloud-provider
        gateway or a customer-registered federation issuer — acting without an
        Anthropic-provisioned account or service account.

        - `type: optional "federated_actor"`

          default: federated_actor

        - `provider: Aws or Azure or Gcp or Oidc`

          - `Aws object`

            Asserting party: the AWS account the organization is bound to.

            - `type: optional "aws"`

              default: aws

            - `account_id: string`

            - `signed_principal: string`

              The AWS-signed ARN of the IAM principal that requested the token.

          - `Azure object`

            Asserting party: the Azure subscription the organization is bound to.

            - `type: optional "azure"`

              default: azure

            - `subscription_id: string`

          - `Gcp object`

            Asserting party: the GCP project the organization is bound to.

            - `type: optional "gcp"`

              default: gcp

            - `project_number: string`

          - `Oidc object`

            Asserting party: a customer-registered OIDC federation issuer.

            - `type: optional "oidc"`

              default: oidc

            - `issuer: optional string or null`

              The federation issuer's URL. Null when the presented credential failed verification.

        - `ip_address: optional string or null`

        - `subject: optional string or null`

          The provider's verified identifier for the caller; its form depends on the provider.

        - `user_agent: optional string or null`

      - `AttestedDeviceActor object`

        An attested mobile device authenticated via Apple App Attest.

        - `type: optional "attested_device_actor"`

          default: attested_device_actor

        - `external_client_id: string`

        - `kid_hash: string`

        - `ip_address: optional string or null`

        - `user_agent: optional string or null`

    - `memory_id: string`

      Tagged memory ID, e.g. "mem_01HX...".

    - `memory_store_id: string`

      Tagged ID of the memory store the memory belongs to, e.g. "memstore_01HX...".

    - `id: optional string`

      Unique identifier for the activity e.g. 'activity_abcd1234'

    - `created_at: optional string`

      When this activity occurred.

      format: date-time

    - `memory_version_id: optional string or null`

      Tagged ID of the memory version produced by this change, e.g. "memver_01HX...". Links this event to the version history.

    - `organization_id: optional string or null`

      Organization ID this activity is associated with

    - `organization_uuid: optional string or null`

      Organization UUID where the activity occurred. Null when the activity is not tied to an organization (for example, login and logout events or calls to the Compliance API).

    - `workspace_id: optional string or null`

      Tagged ID of the workspace the request was scoped to, e.g. "wrkspc_01HX...". For organization-scoped credentials this is the organization's default workspace. May differ from the workspace the store was created in when the store is account-scoped.

  - `PlatformMemoryVersionRedacted object`

    A historical version of an agent memory document was redacted. Redaction scrubs the stored content of a specific version while preserving the version's existence in the history.

    - `type: optional "platform_memory_version_redacted"`

      default: platform_memory_version_redacted

    - `actor: APIActor or UserActor or UnauthenticatedUserActor or 9 more`

      - `APIActor object`

        - `type: optional "api_actor"`

          default: api_actor

        - `api_key_id: string`

        - `ip_address: string`

        - `user_agent: string`

      - `UserActor object`

        - `type: optional "user_actor"`

          default: user_actor

        - `email_address: string`

          format: email

        - `ip_address: string`

        - `user_agent: string`

        - `user_id: string`

      - `UnauthenticatedUserActor object`

        - `type: optional "unauthenticated_user_actor"`

          default: unauthenticated_user_actor

        - `ip_address: string`

        - `user_agent: string`

        - `unauthenticated_email_address: optional string or null`

          format: email

      - `AnthropicActor object`

        - `type: optional "anthropic_actor"`

          default: anthropic_actor

        - `email_address: optional string or null`

          format: email

      - `SystemActor object`

        Automated background processing performed by Anthropic systems, acting
        without a user or customer credential.

        - `type: optional "system_actor"`

          default: system_actor

        - `service: optional string or null`

          Name of the automated process that performed the action, when known.

      - `AgentActor object`

        An agent acting under its own identity rather than a user's.

        - `type: optional "agent_actor"`

          default: agent_actor

        - `agent_id: string`

          The agent's ID, such as "cagt_01HX...".

      - `AdminAPIKeyActor object`

        - `type: optional "admin_api_key_actor"`

          default: admin_api_key_actor

        - `admin_api_key_id: string`

        - `ip_address: string`

        - `user_agent: string`

      - `ServiceAccountActor object`

        - `type: optional "service_account_actor"`

          default: service_account_actor

        - `ip_address: string`

        - `service_account_id: string`

        - `user_agent: string`

      - `ScimDirectorySyncActor object`

        - `type: optional "scim_directory_sync_actor"`

          default: scim_directory_sync_actor

        - `directory_id: string`

        - `workos_event_id: string`

        - `idp_connection_type: optional string or null`

      - `FederatedIdentityActor object`

        A federated external workload authenticated via a verified OIDC token.

        Carries the verified issuer, subject, and audience claims from the
        presented JWT.

        - `type: optional "federated_identity_actor"`

          default: federated_identity_actor

        - `issuer: string`

        - `subject: string`

        - `audience: optional array of string`

        - `ip_address: optional string or null`

        - `user_agent: optional string or null`

      - `FederatedActor object`

        An external identity asserted by a trusted provider — a cloud-provider
        gateway or a customer-registered federation issuer — acting without an
        Anthropic-provisioned account or service account.

        - `type: optional "federated_actor"`

          default: federated_actor

        - `provider: Aws or Azure or Gcp or Oidc`

          - `Aws object`

            Asserting party: the AWS account the organization is bound to.

            - `type: optional "aws"`

              default: aws

            - `account_id: string`

            - `signed_principal: string`

              The AWS-signed ARN of the IAM principal that requested the token.

          - `Azure object`

            Asserting party: the Azure subscription the organization is bound to.

            - `type: optional "azure"`

              default: azure

            - `subscription_id: string`

          - `Gcp object`

            Asserting party: the GCP project the organization is bound to.

            - `type: optional "gcp"`

              default: gcp

            - `project_number: string`

          - `Oidc object`

            Asserting party: a customer-registered OIDC federation issuer.

            - `type: optional "oidc"`

              default: oidc

            - `issuer: optional string or null`

              The federation issuer's URL. Null when the presented credential failed verification.

        - `ip_address: optional string or null`

        - `subject: optional string or null`

          The provider's verified identifier for the caller; its form depends on the provider.

        - `user_agent: optional string or null`

      - `AttestedDeviceActor object`

        An attested mobile device authenticated via Apple App Attest.

        - `type: optional "attested_device_actor"`

          default: attested_device_actor

        - `external_client_id: string`

        - `kid_hash: string`

        - `ip_address: optional string or null`

        - `user_agent: optional string or null`

    - `memory_id: string`

      Tagged ID of the memory the version belongs to, e.g. "mem_01HX...".

    - `memory_store_id: string`

      Tagged ID of the memory store the memory belongs to, e.g. "memstore_01HX...".

    - `memory_version_id: string`

      Tagged memory version ID, e.g. "memver_01HX...".

    - `id: optional string`

      Unique identifier for the activity e.g. 'activity_abcd1234'

    - `created_at: optional string`

      When this activity occurred.

      format: date-time

    - `organization_id: optional string or null`

      Organization ID this activity is associated with

    - `organization_uuid: optional string or null`

      Organization UUID where the activity occurred. Null when the activity is not tied to an organization (for example, login and logout events or calls to the Compliance API).

    - `workspace_id: optional string or null`

      Tagged ID of the workspace the request was scoped to, e.g. "wrkspc_01HX...". For organization-scoped credentials this is the organization's default workspace. May differ from the workspace the store was created in when the store is account-scoped.

  - `PlatformMessageBatchDeleted object`

    A Message Batch, with its results, was deleted via DELETE /v1/messages/batches/{message_batch_id}.

    - `type: optional "platform_message_batch_deleted"`

      default: platform_message_batch_deleted

    - `actor: APIActor or UserActor or UnauthenticatedUserActor or 9 more`

      - `APIActor object`

        - `type: optional "api_actor"`

          default: api_actor

        - `api_key_id: string`

        - `ip_address: string`

        - `user_agent: string`

      - `UserActor object`

        - `type: optional "user_actor"`

          default: user_actor

        - `email_address: string`

          format: email

        - `ip_address: string`

        - `user_agent: string`

        - `user_id: string`

      - `UnauthenticatedUserActor object`

        - `type: optional "unauthenticated_user_actor"`

          default: unauthenticated_user_actor

        - `ip_address: string`

        - `user_agent: string`

        - `unauthenticated_email_address: optional string or null`

          format: email

      - `AnthropicActor object`

        - `type: optional "anthropic_actor"`

          default: anthropic_actor

        - `email_address: optional string or null`

          format: email

      - `SystemActor object`

        Automated background processing performed by Anthropic systems, acting
        without a user or customer credential.

        - `type: optional "system_actor"`

          default: system_actor

        - `service: optional string or null`

          Name of the automated process that performed the action, when known.

      - `AgentActor object`

        An agent acting under its own identity rather than a user's.

        - `type: optional "agent_actor"`

          default: agent_actor

        - `agent_id: string`

          The agent's ID, such as "cagt_01HX...".

      - `AdminAPIKeyActor object`

        - `type: optional "admin_api_key_actor"`

          default: admin_api_key_actor

        - `admin_api_key_id: string`

        - `ip_address: string`

        - `user_agent: string`

      - `ServiceAccountActor object`

        - `type: optional "service_account_actor"`

          default: service_account_actor

        - `ip_address: string`

        - `service_account_id: string`

        - `user_agent: string`

      - `ScimDirectorySyncActor object`

        - `type: optional "scim_directory_sync_actor"`

          default: scim_directory_sync_actor

        - `directory_id: string`

        - `workos_event_id: string`

        - `idp_connection_type: optional string or null`

      - `FederatedIdentityActor object`

        A federated external workload authenticated via a verified OIDC token.

        Carries the verified issuer, subject, and audience claims from the
        presented JWT.

        - `type: optional "federated_identity_actor"`

          default: federated_identity_actor

        - `issuer: string`

        - `subject: string`

        - `audience: optional array of string`

        - `ip_address: optional string or null`

        - `user_agent: optional string or null`

      - `FederatedActor object`

        An external identity asserted by a trusted provider — a cloud-provider
        gateway or a customer-registered federation issuer — acting without an
        Anthropic-provisioned account or service account.

        - `type: optional "federated_actor"`

          default: federated_actor

        - `provider: Aws or Azure or Gcp or Oidc`

          - `Aws object`

            Asserting party: the AWS account the organization is bound to.

            - `type: optional "aws"`

              default: aws

            - `account_id: string`

            - `signed_principal: string`

              The AWS-signed ARN of the IAM principal that requested the token.

          - `Azure object`

            Asserting party: the Azure subscription the organization is bound to.

            - `type: optional "azure"`

              default: azure

            - `subscription_id: string`

          - `Gcp object`

            Asserting party: the GCP project the organization is bound to.

            - `type: optional "gcp"`

              default: gcp

            - `project_number: string`

          - `Oidc object`

            Asserting party: a customer-registered OIDC federation issuer.

            - `type: optional "oidc"`

              default: oidc

            - `issuer: optional string or null`

              The federation issuer's URL. Null when the presented credential failed verification.

        - `ip_address: optional string or null`

        - `subject: optional string or null`

          The provider's verified identifier for the caller; its form depends on the provider.

        - `user_agent: optional string or null`

      - `AttestedDeviceActor object`

        An attested mobile device authenticated via Apple App Attest.

        - `type: optional "attested_device_actor"`

          default: attested_device_actor

        - `external_client_id: string`

        - `kid_hash: string`

        - `ip_address: optional string or null`

        - `user_agent: optional string or null`

    - `message_batch_id: string`

      The ID of the deleted Message Batch, e.g. "msgbatch_01HX...".

    - `id: optional string`

      Unique identifier for the activity e.g. 'activity_abcd1234'

    - `created_at: optional string`

      When this activity occurred.

      format: date-time

    - `organization_id: optional string or null`

      Organization ID this activity is associated with

    - `organization_uuid: optional string or null`

      Organization UUID where the activity occurred. Null when the activity is not tied to an organization (for example, login and logout events or calls to the Compliance API).

  - `PlatformOAuthAppClientSecretCreated object`

    A client secret was created for an OAuth app, so the app can authenticate with it.

    - `type: optional "platform_oauth_app_client_secret_created"`

      default: platform_oauth_app_client_secret_created

    - `actor: APIActor or UserActor or UnauthenticatedUserActor or 9 more`

      - `APIActor object`

        - `type: optional "api_actor"`

          default: api_actor

        - `api_key_id: string`

        - `ip_address: string`

        - `user_agent: string`

      - `UserActor object`

        - `type: optional "user_actor"`

          default: user_actor

        - `email_address: string`

          format: email

        - `ip_address: string`

        - `user_agent: string`

        - `user_id: string`

      - `UnauthenticatedUserActor object`

        - `type: optional "unauthenticated_user_actor"`

          default: unauthenticated_user_actor

        - `ip_address: string`

        - `user_agent: string`

        - `unauthenticated_email_address: optional string or null`

          format: email

      - `AnthropicActor object`

        - `type: optional "anthropic_actor"`

          default: anthropic_actor

        - `email_address: optional string or null`

          format: email

      - `SystemActor object`

        Automated background processing performed by Anthropic systems, acting
        without a user or customer credential.

        - `type: optional "system_actor"`

          default: system_actor

        - `service: optional string or null`

          Name of the automated process that performed the action, when known.

      - `AgentActor object`

        An agent acting under its own identity rather than a user's.

        - `type: optional "agent_actor"`

          default: agent_actor

        - `agent_id: string`

          The agent's ID, such as "cagt_01HX...".

      - `AdminAPIKeyActor object`

        - `type: optional "admin_api_key_actor"`

          default: admin_api_key_actor

        - `admin_api_key_id: string`

        - `ip_address: string`

        - `user_agent: string`

      - `ServiceAccountActor object`

        - `type: optional "service_account_actor"`

          default: service_account_actor

        - `ip_address: string`

        - `service_account_id: string`

        - `user_agent: string`

      - `ScimDirectorySyncActor object`

        - `type: optional "scim_directory_sync_actor"`

          default: scim_directory_sync_actor

        - `directory_id: string`

        - `workos_event_id: string`

        - `idp_connection_type: optional string or null`

      - `FederatedIdentityActor object`

        A federated external workload authenticated via a verified OIDC token.

        Carries the verified issuer, subject, and audience claims from the
        presented JWT.

        - `type: optional "federated_identity_actor"`

          default: federated_identity_actor

        - `issuer: string`

        - `subject: string`

        - `audience: optional array of string`

        - `ip_address: optional string or null`

        - `user_agent: optional string or null`

      - `FederatedActor object`

        An external identity asserted by a trusted provider — a cloud-provider
        gateway or a customer-registered federation issuer — acting without an
        Anthropic-provisioned account or service account.

        - `type: optional "federated_actor"`

          default: federated_actor

        - `provider: Aws or Azure or Gcp or Oidc`

          - `Aws object`

            Asserting party: the AWS account the organization is bound to.

            - `type: optional "aws"`

              default: aws

            - `account_id: string`

            - `signed_principal: string`

              The AWS-signed ARN of the IAM principal that requested the token.

          - `Azure object`

            Asserting party: the Azure subscription the organization is bound to.

            - `type: optional "azure"`

              default: azure

            - `subscription_id: string`

          - `Gcp object`

            Asserting party: the GCP project the organization is bound to.

            - `type: optional "gcp"`

              default: gcp

            - `project_number: string`

          - `Oidc object`

            Asserting party: a customer-registered OIDC federation issuer.

            - `type: optional "oidc"`

              default: oidc

            - `issuer: optional string or null`

              The federation issuer's URL. Null when the presented credential failed verification.

        - `ip_address: optional string or null`

        - `subject: optional string or null`

          The provider's verified identifier for the caller; its form depends on the provider.

        - `user_agent: optional string or null`

      - `AttestedDeviceActor object`

        An attested mobile device authenticated via Apple App Attest.

        - `type: optional "attested_device_actor"`

          default: attested_device_actor

        - `external_client_id: string`

        - `kid_hash: string`

        - `ip_address: optional string or null`

        - `user_agent: optional string or null`

    - `oauth_app_id: string`

      Tagged ID of the OAuth app the secret belongs to

    - `oauth_client_secret_id: string`

      Tagged ID of the new client secret. It identifies the secret and is not the secret.

    - `id: optional string`

      Unique identifier for the activity e.g. 'activity_abcd1234'

    - `created_at: optional string`

      When this activity occurred.

      format: date-time

    - `organization_id: optional string or null`

      Organization ID this activity is associated with

    - `organization_uuid: optional string or null`

      Organization UUID where the activity occurred. Null when the activity is not tied to an organization (for example, login and logout events or calls to the Compliance API).

  - `PlatformOAuthAppClientSecretRevoked object`

    A client secret of an OAuth app was revoked, so the app can no longer authenticate with it.

    - `type: optional "platform_oauth_app_client_secret_revoked"`

      default: platform_oauth_app_client_secret_revoked

    - `actor: APIActor or UserActor or UnauthenticatedUserActor or 9 more`

      - `APIActor object`

        - `type: optional "api_actor"`

          default: api_actor

        - `api_key_id: string`

        - `ip_address: string`

        - `user_agent: string`

      - `UserActor object`

        - `type: optional "user_actor"`

          default: user_actor

        - `email_address: string`

          format: email

        - `ip_address: string`

        - `user_agent: string`

        - `user_id: string`

      - `UnauthenticatedUserActor object`

        - `type: optional "unauthenticated_user_actor"`

          default: unauthenticated_user_actor

        - `ip_address: string`

        - `user_agent: string`

        - `unauthenticated_email_address: optional string or null`

          format: email

      - `AnthropicActor object`

        - `type: optional "anthropic_actor"`

          default: anthropic_actor

        - `email_address: optional string or null`

          format: email

      - `SystemActor object`

        Automated background processing performed by Anthropic systems, acting
        without a user or customer credential.

        - `type: optional "system_actor"`

          default: system_actor

        - `service: optional string or null`

          Name of the automated process that performed the action, when known.

      - `AgentActor object`

        An agent acting under its own identity rather than a user's.

        - `type: optional "agent_actor"`

          default: agent_actor

        - `agent_id: string`

          The agent's ID, such as "cagt_01HX...".

      - `AdminAPIKeyActor object`

        - `type: optional "admin_api_key_actor"`

          default: admin_api_key_actor

        - `admin_api_key_id: string`

        - `ip_address: string`

        - `user_agent: string`

      - `ServiceAccountActor object`

        - `type: optional "service_account_actor"`

          default: service_account_actor

        - `ip_address: string`

        - `service_account_id: string`

        - `user_agent: string`

      - `ScimDirectorySyncActor object`

        - `type: optional "scim_directory_sync_actor"`

          default: scim_directory_sync_actor

        - `directory_id: string`

        - `workos_event_id: string`

        - `idp_connection_type: optional string or null`

      - `FederatedIdentityActor object`

        A federated external workload authenticated via a verified OIDC token.

        Carries the verified issuer, subject, and audience claims from the
        presented JWT.

        - `type: optional "federated_identity_actor"`

          default: federated_identity_actor

        - `issuer: string`

        - `subject: string`

        - `audience: optional array of string`

        - `ip_address: optional string or null`

        - `user_agent: optional string or null`

      - `FederatedActor object`

        An external identity asserted by a trusted provider — a cloud-provider
        gateway or a customer-registered federation issuer — acting without an
        Anthropic-provisioned account or service account.

        - `type: optional "federated_actor"`

          default: federated_actor

        - `provider: Aws or Azure or Gcp or Oidc`

          - `Aws object`

            Asserting party: the AWS account the organization is bound to.

            - `type: optional "aws"`

              default: aws

            - `account_id: string`

            - `signed_principal: string`

              The AWS-signed ARN of the IAM principal that requested the token.

          - `Azure object`

            Asserting party: the Azure subscription the organization is bound to.

            - `type: optional "azure"`

              default: azure

            - `subscription_id: string`

          - `Gcp object`

            Asserting party: the GCP project the organization is bound to.

            - `type: optional "gcp"`

              default: gcp

            - `project_number: string`

          - `Oidc object`

            Asserting party: a customer-registered OIDC federation issuer.

            - `type: optional "oidc"`

              default: oidc

            - `issuer: optional string or null`

              The federation issuer's URL. Null when the presented credential failed verification.

        - `ip_address: optional string or null`

        - `subject: optional string or null`

          The provider's verified identifier for the caller; its form depends on the provider.

        - `user_agent: optional string or null`

      - `AttestedDeviceActor object`

        An attested mobile device authenticated via Apple App Attest.

        - `type: optional "attested_device_actor"`

          default: attested_device_actor

        - `external_client_id: string`

        - `kid_hash: string`

        - `ip_address: optional string or null`

        - `user_agent: optional string or null`

    - `oauth_app_id: string`

      Tagged ID of the OAuth app the secret belonged to

    - `oauth_client_secret_id: string`

      Tagged ID of the revoked client secret. It identifies the secret and is not the secret.

    - `id: optional string`

      Unique identifier for the activity e.g. 'activity_abcd1234'

    - `created_at: optional string`

      When this activity occurred.

      format: date-time

    - `organization_id: optional string or null`

      Organization ID this activity is associated with

    - `organization_uuid: optional string or null`

      Organization UUID where the activity occurred. Null when the activity is not tied to an organization (for example, login and logout events or calls to the Compliance API).

  - `PlatformOAuthAppCreated object`

    An OAuth app was created.

    - `type: optional "platform_oauth_app_created"`

      default: platform_oauth_app_created

    - `actor: APIActor or UserActor or UnauthenticatedUserActor or 9 more`

      - `APIActor object`

        - `type: optional "api_actor"`

          default: api_actor

        - `api_key_id: string`

        - `ip_address: string`

        - `user_agent: string`

      - `UserActor object`

        - `type: optional "user_actor"`

          default: user_actor

        - `email_address: string`

          format: email

        - `ip_address: string`

        - `user_agent: string`

        - `user_id: string`

      - `UnauthenticatedUserActor object`

        - `type: optional "unauthenticated_user_actor"`

          default: unauthenticated_user_actor

        - `ip_address: string`

        - `user_agent: string`

        - `unauthenticated_email_address: optional string or null`

          format: email

      - `AnthropicActor object`

        - `type: optional "anthropic_actor"`

          default: anthropic_actor

        - `email_address: optional string or null`

          format: email

      - `SystemActor object`

        Automated background processing performed by Anthropic systems, acting
        without a user or customer credential.

        - `type: optional "system_actor"`

          default: system_actor

        - `service: optional string or null`

          Name of the automated process that performed the action, when known.

      - `AgentActor object`

        An agent acting under its own identity rather than a user's.

        - `type: optional "agent_actor"`

          default: agent_actor

        - `agent_id: string`

          The agent's ID, such as "cagt_01HX...".

      - `AdminAPIKeyActor object`

        - `type: optional "admin_api_key_actor"`

          default: admin_api_key_actor

        - `admin_api_key_id: string`

        - `ip_address: string`

        - `user_agent: string`

      - `ServiceAccountActor object`

        - `type: optional "service_account_actor"`

          default: service_account_actor

        - `ip_address: string`

        - `service_account_id: string`

        - `user_agent: string`

      - `ScimDirectorySyncActor object`

        - `type: optional "scim_directory_sync_actor"`

          default: scim_directory_sync_actor

        - `directory_id: string`

        - `workos_event_id: string`

        - `idp_connection_type: optional string or null`

      - `FederatedIdentityActor object`

        A federated external workload authenticated via a verified OIDC token.

        Carries the verified issuer, subject, and audience claims from the
        presented JWT.

        - `type: optional "federated_identity_actor"`

          default: federated_identity_actor

        - `issuer: string`

        - `subject: string`

        - `audience: optional array of string`

        - `ip_address: optional string or null`

        - `user_agent: optional string or null`

      - `FederatedActor object`

        An external identity asserted by a trusted provider — a cloud-provider
        gateway or a customer-registered federation issuer — acting without an
        Anthropic-provisioned account or service account.

        - `type: optional "federated_actor"`

          default: federated_actor

        - `provider: Aws or Azure or Gcp or Oidc`

          - `Aws object`

            Asserting party: the AWS account the organization is bound to.

            - `type: optional "aws"`

              default: aws

            - `account_id: string`

            - `signed_principal: string`

              The AWS-signed ARN of the IAM principal that requested the token.

          - `Azure object`

            Asserting party: the Azure subscription the organization is bound to.

            - `type: optional "azure"`

              default: azure

            - `subscription_id: string`

          - `Gcp object`

            Asserting party: the GCP project the organization is bound to.

            - `type: optional "gcp"`

              default: gcp

            - `project_number: string`

          - `Oidc object`

            Asserting party: a customer-registered OIDC federation issuer.

            - `type: optional "oidc"`

              default: oidc

            - `issuer: optional string or null`

              The federation issuer's URL. Null when the presented credential failed verification.

        - `ip_address: optional string or null`

        - `subject: optional string or null`

          The provider's verified identifier for the caller; its form depends on the provider.

        - `user_agent: optional string or null`

      - `AttestedDeviceActor object`

        An attested mobile device authenticated via Apple App Attest.

        - `type: optional "attested_device_actor"`

          default: attested_device_actor

        - `external_client_id: string`

        - `kid_hash: string`

        - `ip_address: optional string or null`

        - `user_agent: optional string or null`

    - `oauth_app_id: string`

      Tagged ID of the created app

    - `id: optional string`

      Unique identifier for the activity e.g. 'activity_abcd1234'

    - `created_at: optional string`

      When this activity occurred.

      format: date-time

    - `operator_service_account_id: optional string or null`

      Tagged ID of the app's operator service account, which the app's back end authenticates as when it calls the Claude API. Null or absent if none was set when the app was created, and for an app that uses Apple App Attest.

    - `organization_id: optional string or null`

      Organization ID this activity is associated with

    - `organization_uuid: optional string or null`

      Organization UUID where the activity occurred. Null when the activity is not tied to an organization (for example, login and logout events or calls to the Compliance API).

    - `redirect_uris: optional array of string`

      URIs that users may be sent back to after they authorize the app. Empty for an app that uses Apple App Attest.

    - `workspace_id: optional string or null`

      Tagged ID of the workspace the app is scoped to. Null or absent if the app is not scoped to a workspace.

  - `PlatformOAuthAppRevoked object`

    An OAuth app was revoked.

    - `type: optional "platform_oauth_app_revoked"`

      default: platform_oauth_app_revoked

    - `actor: APIActor or UserActor or UnauthenticatedUserActor or 9 more`

      - `APIActor object`

        - `type: optional "api_actor"`

          default: api_actor

        - `api_key_id: string`

        - `ip_address: string`

        - `user_agent: string`

      - `UserActor object`

        - `type: optional "user_actor"`

          default: user_actor

        - `email_address: string`

          format: email

        - `ip_address: string`

        - `user_agent: string`

        - `user_id: string`

      - `UnauthenticatedUserActor object`

        - `type: optional "unauthenticated_user_actor"`

          default: unauthenticated_user_actor

        - `ip_address: string`

        - `user_agent: string`

        - `unauthenticated_email_address: optional string or null`

          format: email

      - `AnthropicActor object`

        - `type: optional "anthropic_actor"`

          default: anthropic_actor

        - `email_address: optional string or null`

          format: email

      - `SystemActor object`

        Automated background processing performed by Anthropic systems, acting
        without a user or customer credential.

        - `type: optional "system_actor"`

          default: system_actor

        - `service: optional string or null`

          Name of the automated process that performed the action, when known.

      - `AgentActor object`

        An agent acting under its own identity rather than a user's.

        - `type: optional "agent_actor"`

          default: agent_actor

        - `agent_id: string`

          The agent's ID, such as "cagt_01HX...".

      - `AdminAPIKeyActor object`

        - `type: optional "admin_api_key_actor"`

          default: admin_api_key_actor

        - `admin_api_key_id: string`

        - `ip_address: string`

        - `user_agent: string`

      - `ServiceAccountActor object`

        - `type: optional "service_account_actor"`

          default: service_account_actor

        - `ip_address: string`

        - `service_account_id: string`

        - `user_agent: string`

      - `ScimDirectorySyncActor object`

        - `type: optional "scim_directory_sync_actor"`

          default: scim_directory_sync_actor

        - `directory_id: string`

        - `workos_event_id: string`

        - `idp_connection_type: optional string or null`

      - `FederatedIdentityActor object`

        A federated external workload authenticated via a verified OIDC token.

        Carries the verified issuer, subject, and audience claims from the
        presented JWT.

        - `type: optional "federated_identity_actor"`

          default: federated_identity_actor

        - `issuer: string`

        - `subject: string`

        - `audience: optional array of string`

        - `ip_address: optional string or null`

        - `user_agent: optional string or null`

      - `FederatedActor object`

        An external identity asserted by a trusted provider — a cloud-provider
        gateway or a customer-registered federation issuer — acting without an
        Anthropic-provisioned account or service account.

        - `type: optional "federated_actor"`

          default: federated_actor

        - `provider: Aws or Azure or Gcp or Oidc`

          - `Aws object`

            Asserting party: the AWS account the organization is bound to.

            - `type: optional "aws"`

              default: aws

            - `account_id: string`

            - `signed_principal: string`

              The AWS-signed ARN of the IAM principal that requested the token.

          - `Azure object`

            Asserting party: the Azure subscription the organization is bound to.

            - `type: optional "azure"`

              default: azure

            - `subscription_id: string`

          - `Gcp object`

            Asserting party: the GCP project the organization is bound to.

            - `type: optional "gcp"`

              default: gcp

            - `project_number: string`

          - `Oidc object`

            Asserting party: a customer-registered OIDC federation issuer.

            - `type: optional "oidc"`

              default: oidc

            - `issuer: optional string or null`

              The federation issuer's URL. Null when the presented credential failed verification.

        - `ip_address: optional string or null`

        - `subject: optional string or null`

          The provider's verified identifier for the caller; its form depends on the provider.

        - `user_agent: optional string or null`

      - `AttestedDeviceActor object`

        An attested mobile device authenticated via Apple App Attest.

        - `type: optional "attested_device_actor"`

          default: attested_device_actor

        - `external_client_id: string`

        - `kid_hash: string`

        - `ip_address: optional string or null`

        - `user_agent: optional string or null`

    - `oauth_app_id: string`

      Tagged ID of the revoked app

    - `id: optional string`

      Unique identifier for the activity e.g. 'activity_abcd1234'

    - `created_at: optional string`

      When this activity occurred.

      format: date-time

    - `organization_id: optional string or null`

      Organization ID this activity is associated with

    - `organization_uuid: optional string or null`

      Organization UUID where the activity occurred. Null when the activity is not tied to an organization (for example, login and logout events or calls to the Compliance API).

  - `PlatformOAuthAppUpdated object`

    An OAuth app was updated.

    - `type: optional "platform_oauth_app_updated"`

      default: platform_oauth_app_updated

    - `actor: APIActor or UserActor or UnauthenticatedUserActor or 9 more`

      - `APIActor object`

        - `type: optional "api_actor"`

          default: api_actor

        - `api_key_id: string`

        - `ip_address: string`

        - `user_agent: string`

      - `UserActor object`

        - `type: optional "user_actor"`

          default: user_actor

        - `email_address: string`

          format: email

        - `ip_address: string`

        - `user_agent: string`

        - `user_id: string`

      - `UnauthenticatedUserActor object`

        - `type: optional "unauthenticated_user_actor"`

          default: unauthenticated_user_actor

        - `ip_address: string`

        - `user_agent: string`

        - `unauthenticated_email_address: optional string or null`

          format: email

      - `AnthropicActor object`

        - `type: optional "anthropic_actor"`

          default: anthropic_actor

        - `email_address: optional string or null`

          format: email

      - `SystemActor object`

        Automated background processing performed by Anthropic systems, acting
        without a user or customer credential.

        - `type: optional "system_actor"`

          default: system_actor

        - `service: optional string or null`

          Name of the automated process that performed the action, when known.

      - `AgentActor object`

        An agent acting under its own identity rather than a user's.

        - `type: optional "agent_actor"`

          default: agent_actor

        - `agent_id: string`

          The agent's ID, such as "cagt_01HX...".

      - `AdminAPIKeyActor object`

        - `type: optional "admin_api_key_actor"`

          default: admin_api_key_actor

        - `admin_api_key_id: string`

        - `ip_address: string`

        - `user_agent: string`

      - `ServiceAccountActor object`

        - `type: optional "service_account_actor"`

          default: service_account_actor

        - `ip_address: string`

        - `service_account_id: string`

        - `user_agent: string`

      - `ScimDirectorySyncActor object`

        - `type: optional "scim_directory_sync_actor"`

          default: scim_directory_sync_actor

        - `directory_id: string`

        - `workos_event_id: string`

        - `idp_connection_type: optional string or null`

      - `FederatedIdentityActor object`

        A federated external workload authenticated via a verified OIDC token.

        Carries the verified issuer, subject, and audience claims from the
        presented JWT.

        - `type: optional "federated_identity_actor"`

          default: federated_identity_actor

        - `issuer: string`

        - `subject: string`

        - `audience: optional array of string`

        - `ip_address: optional string or null`

        - `user_agent: optional string or null`

      - `FederatedActor object`

        An external identity asserted by a trusted provider — a cloud-provider
        gateway or a customer-registered federation issuer — acting without an
        Anthropic-provisioned account or service account.

        - `type: optional "federated_actor"`

          default: federated_actor

        - `provider: Aws or Azure or Gcp or Oidc`

          - `Aws object`

            Asserting party: the AWS account the organization is bound to.

            - `type: optional "aws"`

              default: aws

            - `account_id: string`

            - `signed_principal: string`

              The AWS-signed ARN of the IAM principal that requested the token.

          - `Azure object`

            Asserting party: the Azure subscription the organization is bound to.

            - `type: optional "azure"`

              default: azure

            - `subscription_id: string`

          - `Gcp object`

            Asserting party: the GCP project the organization is bound to.

            - `type: optional "gcp"`

              default: gcp

            - `project_number: string`

          - `Oidc object`

            Asserting party: a customer-registered OIDC federation issuer.

            - `type: optional "oidc"`

              default: oidc

            - `issuer: optional string or null`

              The federation issuer's URL. Null when the presented credential failed verification.

        - `ip_address: optional string or null`

        - `subject: optional string or null`

          The provider's verified identifier for the caller; its form depends on the provider.

        - `user_agent: optional string or null`

      - `AttestedDeviceActor object`

        An attested mobile device authenticated via Apple App Attest.

        - `type: optional "attested_device_actor"`

          default: attested_device_actor

        - `external_client_id: string`

        - `kid_hash: string`

        - `ip_address: optional string or null`

        - `user_agent: optional string or null`

    - `oauth_app_id: string`

      Tagged ID of the updated app

    - `id: optional string`

      Unique identifier for the activity e.g. 'activity_abcd1234'

    - `created_at: optional string`

      When this activity occurred.

      format: date-time

    - `organization_id: optional string or null`

      Organization ID this activity is associated with

    - `organization_uuid: optional string or null`

      Organization UUID where the activity occurred. Null when the activity is not tied to an organization (for example, login and logout events or calls to the Compliance API).

    - `updates: optional array of object`

      The field-level changes applied in this update

      - `type: "apple_ios_attestation_environment" or "apple_ios_bundles" or "client_federation_rule_id" or 11 more`

        The OAuth app field that changed

        - `"apple_ios_attestation_environment"`

        - `"apple_ios_bundles"`

        - `"client_federation_rule_id"`

        - `"display_name"`

        - `"homepage_uri"`

        - `"logo_image_sha256"`

        - `"logo_uri"`

        - `"name"`

        - `"redirect_uris"`

        - `"scopes"`

        - `"status"`

        - `"unspecified"`

        - `"user_restrictions"`

        - `"verification_status"`

      - `current_value: string`

        Field value immediately after this change

      - `previous_value: string`

        Field value immediately before this change

  - `PlatformOAuthConnectionGranted object`

    A member of the organization approved an OAuth app's request to connect, creating a new OAuth connection.

    - `type: optional "platform_oauth_connection_granted"`

      default: platform_oauth_connection_granted

    - `actor: APIActor or UserActor or UnauthenticatedUserActor or 9 more`

      - `APIActor object`

        - `type: optional "api_actor"`

          default: api_actor

        - `api_key_id: string`

        - `ip_address: string`

        - `user_agent: string`

      - `UserActor object`

        - `type: optional "user_actor"`

          default: user_actor

        - `email_address: string`

          format: email

        - `ip_address: string`

        - `user_agent: string`

        - `user_id: string`

      - `UnauthenticatedUserActor object`

        - `type: optional "unauthenticated_user_actor"`

          default: unauthenticated_user_actor

        - `ip_address: string`

        - `user_agent: string`

        - `unauthenticated_email_address: optional string or null`

          format: email

      - `AnthropicActor object`

        - `type: optional "anthropic_actor"`

          default: anthropic_actor

        - `email_address: optional string or null`

          format: email

      - `SystemActor object`

        Automated background processing performed by Anthropic systems, acting
        without a user or customer credential.

        - `type: optional "system_actor"`

          default: system_actor

        - `service: optional string or null`

          Name of the automated process that performed the action, when known.

      - `AgentActor object`

        An agent acting under its own identity rather than a user's.

        - `type: optional "agent_actor"`

          default: agent_actor

        - `agent_id: string`

          The agent's ID, such as "cagt_01HX...".

      - `AdminAPIKeyActor object`

        - `type: optional "admin_api_key_actor"`

          default: admin_api_key_actor

        - `admin_api_key_id: string`

        - `ip_address: string`

        - `user_agent: string`

      - `ServiceAccountActor object`

        - `type: optional "service_account_actor"`

          default: service_account_actor

        - `ip_address: string`

        - `service_account_id: string`

        - `user_agent: string`

      - `ScimDirectorySyncActor object`

        - `type: optional "scim_directory_sync_actor"`

          default: scim_directory_sync_actor

        - `directory_id: string`

        - `workos_event_id: string`

        - `idp_connection_type: optional string or null`

      - `FederatedIdentityActor object`

        A federated external workload authenticated via a verified OIDC token.

        Carries the verified issuer, subject, and audience claims from the
        presented JWT.

        - `type: optional "federated_identity_actor"`

          default: federated_identity_actor

        - `issuer: string`

        - `subject: string`

        - `audience: optional array of string`

        - `ip_address: optional string or null`

        - `user_agent: optional string or null`

      - `FederatedActor object`

        An external identity asserted by a trusted provider — a cloud-provider
        gateway or a customer-registered federation issuer — acting without an
        Anthropic-provisioned account or service account.

        - `type: optional "federated_actor"`

          default: federated_actor

        - `provider: Aws or Azure or Gcp or Oidc`

          - `Aws object`

            Asserting party: the AWS account the organization is bound to.

            - `type: optional "aws"`

              default: aws

            - `account_id: string`

            - `signed_principal: string`

              The AWS-signed ARN of the IAM principal that requested the token.

          - `Azure object`

            Asserting party: the Azure subscription the organization is bound to.

            - `type: optional "azure"`

              default: azure

            - `subscription_id: string`

          - `Gcp object`

            Asserting party: the GCP project the organization is bound to.

            - `type: optional "gcp"`

              default: gcp

            - `project_number: string`

          - `Oidc object`

            Asserting party: a customer-registered OIDC federation issuer.

            - `type: optional "oidc"`

              default: oidc

            - `issuer: optional string or null`

              The federation issuer's URL. Null when the presented credential failed verification.

        - `ip_address: optional string or null`

        - `subject: optional string or null`

          The provider's verified identifier for the caller; its form depends on the provider.

        - `user_agent: optional string or null`

      - `AttestedDeviceActor object`

        An attested mobile device authenticated via Apple App Attest.

        - `type: optional "attested_device_actor"`

          default: attested_device_actor

        - `external_client_id: string`

        - `kid_hash: string`

        - `ip_address: optional string or null`

        - `user_agent: optional string or null`

    - `oauth_client_id: string`

      OAuth client ID of the app the connection was granted to: either a tagged ID (clid_…), which may belong to an app another organization registered, or an untagged UUID

    - `oauth_connection_id: string`

      Tagged ID of the granted OAuth connection

    - `id: optional string`

      Unique identifier for the activity e.g. 'activity_abcd1234'

    - `created_at: optional string`

      When this activity occurred.

      format: date-time

    - `organization_id: optional string or null`

      Organization ID this activity is associated with

    - `organization_uuid: optional string or null`

      Organization UUID where the activity occurred. Null when the activity is not tied to an organization (for example, login and logout events or calls to the Compliance API).

  - `PlatformOAuthConnectionRevoked object`

    An OAuth connection, the consent given to an OAuth app, was revoked, so the app can no longer get new tokens through it. Not every revocation is recorded. One by the app, or by the organization that registered the app, is recorded, if at all, only in that organization.

    - `type: optional "platform_oauth_connection_revoked"`

      default: platform_oauth_connection_revoked

    - `actor: APIActor or UserActor or UnauthenticatedUserActor or 9 more`

      - `APIActor object`

        - `type: optional "api_actor"`

          default: api_actor

        - `api_key_id: string`

        - `ip_address: string`

        - `user_agent: string`

      - `UserActor object`

        - `type: optional "user_actor"`

          default: user_actor

        - `email_address: string`

          format: email

        - `ip_address: string`

        - `user_agent: string`

        - `user_id: string`

      - `UnauthenticatedUserActor object`

        - `type: optional "unauthenticated_user_actor"`

          default: unauthenticated_user_actor

        - `ip_address: string`

        - `user_agent: string`

        - `unauthenticated_email_address: optional string or null`

          format: email

      - `AnthropicActor object`

        - `type: optional "anthropic_actor"`

          default: anthropic_actor

        - `email_address: optional string or null`

          format: email

      - `SystemActor object`

        Automated background processing performed by Anthropic systems, acting
        without a user or customer credential.

        - `type: optional "system_actor"`

          default: system_actor

        - `service: optional string or null`

          Name of the automated process that performed the action, when known.

      - `AgentActor object`

        An agent acting under its own identity rather than a user's.

        - `type: optional "agent_actor"`

          default: agent_actor

        - `agent_id: string`

          The agent's ID, such as "cagt_01HX...".

      - `AdminAPIKeyActor object`

        - `type: optional "admin_api_key_actor"`

          default: admin_api_key_actor

        - `admin_api_key_id: string`

        - `ip_address: string`

        - `user_agent: string`

      - `ServiceAccountActor object`

        - `type: optional "service_account_actor"`

          default: service_account_actor

        - `ip_address: string`

        - `service_account_id: string`

        - `user_agent: string`

      - `ScimDirectorySyncActor object`

        - `type: optional "scim_directory_sync_actor"`

          default: scim_directory_sync_actor

        - `directory_id: string`

        - `workos_event_id: string`

        - `idp_connection_type: optional string or null`

      - `FederatedIdentityActor object`

        A federated external workload authenticated via a verified OIDC token.

        Carries the verified issuer, subject, and audience claims from the
        presented JWT.

        - `type: optional "federated_identity_actor"`

          default: federated_identity_actor

        - `issuer: string`

        - `subject: string`

        - `audience: optional array of string`

        - `ip_address: optional string or null`

        - `user_agent: optional string or null`

      - `FederatedActor object`

        An external identity asserted by a trusted provider — a cloud-provider
        gateway or a customer-registered federation issuer — acting without an
        Anthropic-provisioned account or service account.

        - `type: optional "federated_actor"`

          default: federated_actor

        - `provider: Aws or Azure or Gcp or Oidc`

          - `Aws object`

            Asserting party: the AWS account the organization is bound to.

            - `type: optional "aws"`

              default: aws

            - `account_id: string`

            - `signed_principal: string`

              The AWS-signed ARN of the IAM principal that requested the token.

          - `Azure object`

            Asserting party: the Azure subscription the organization is bound to.

            - `type: optional "azure"`

              default: azure

            - `subscription_id: string`

          - `Gcp object`

            Asserting party: the GCP project the organization is bound to.

            - `type: optional "gcp"`

              default: gcp

            - `project_number: string`

          - `Oidc object`

            Asserting party: a customer-registered OIDC federation issuer.

            - `type: optional "oidc"`

              default: oidc

            - `issuer: optional string or null`

              The federation issuer's URL. Null when the presented credential failed verification.

        - `ip_address: optional string or null`

        - `subject: optional string or null`

          The provider's verified identifier for the caller; its form depends on the provider.

        - `user_agent: optional string or null`

      - `AttestedDeviceActor object`

        An attested mobile device authenticated via Apple App Attest.

        - `type: optional "attested_device_actor"`

          default: attested_device_actor

        - `external_client_id: string`

        - `kid_hash: string`

        - `ip_address: optional string or null`

        - `user_agent: optional string or null`

    - `oauth_client_id: string`

      OAuth client ID of the app the connection was granted to: either a tagged ID (clid_…), which may belong to an app another organization registered, or an untagged UUID

    - `oauth_connection_id: string`

      Tagged ID of the revoked OAuth connection

    - `id: optional string`

      Unique identifier for the activity e.g. 'activity_abcd1234'

    - `created_at: optional string`

      When this activity occurred.

      format: date-time

    - `organization_id: optional string or null`

      Organization ID this activity is associated with

    - `organization_uuid: optional string or null`

      Organization UUID where the activity occurred. Null when the activity is not tied to an organization (for example, login and logout events or calls to the Compliance API).

    - `reason: optional "refresh_token_reused" or "superseded" or "unspecified" or null`

      Why the connection was revoked. `superseded`: a member's newer approval of the same app ended this connection; the record's actor is that member. `refresh_token_reused`: a refresh token issued through this connection was presented after it had already been replaced or revoked; the actor is a system actor, because no person acted. Absent when a person revoked the connection directly (the actor says who), when the app itself revoked it, when a system actor revoked it for a reason not listed here, and on older records. Values may be added over time; treat an unrecognized value as another reason. `unspecified` is never recorded.

      - `"refresh_token_reused"`

      - `"superseded"`

      - `"unspecified"`

  - `PlatformOrganizationCreated object`

    An owner of the organization created a Claude Console organization under the same parent organization.

    - `type: optional "platform_organization_created"`

      default: platform_organization_created

    - `actor: APIActor or UserActor or UnauthenticatedUserActor or 9 more`

      - `APIActor object`

        - `type: optional "api_actor"`

          default: api_actor

        - `api_key_id: string`

        - `ip_address: string`

        - `user_agent: string`

      - `UserActor object`

        - `type: optional "user_actor"`

          default: user_actor

        - `email_address: string`

          format: email

        - `ip_address: string`

        - `user_agent: string`

        - `user_id: string`

      - `UnauthenticatedUserActor object`

        - `type: optional "unauthenticated_user_actor"`

          default: unauthenticated_user_actor

        - `ip_address: string`

        - `user_agent: string`

        - `unauthenticated_email_address: optional string or null`

          format: email

      - `AnthropicActor object`

        - `type: optional "anthropic_actor"`

          default: anthropic_actor

        - `email_address: optional string or null`

          format: email

      - `SystemActor object`

        Automated background processing performed by Anthropic systems, acting
        without a user or customer credential.

        - `type: optional "system_actor"`

          default: system_actor

        - `service: optional string or null`

          Name of the automated process that performed the action, when known.

      - `AgentActor object`

        An agent acting under its own identity rather than a user's.

        - `type: optional "agent_actor"`

          default: agent_actor

        - `agent_id: string`

          The agent's ID, such as "cagt_01HX...".

      - `AdminAPIKeyActor object`

        - `type: optional "admin_api_key_actor"`

          default: admin_api_key_actor

        - `admin_api_key_id: string`

        - `ip_address: string`

        - `user_agent: string`

      - `ServiceAccountActor object`

        - `type: optional "service_account_actor"`

          default: service_account_actor

        - `ip_address: string`

        - `service_account_id: string`

        - `user_agent: string`

      - `ScimDirectorySyncActor object`

        - `type: optional "scim_directory_sync_actor"`

          default: scim_directory_sync_actor

        - `directory_id: string`

        - `workos_event_id: string`

        - `idp_connection_type: optional string or null`

      - `FederatedIdentityActor object`

        A federated external workload authenticated via a verified OIDC token.

        Carries the verified issuer, subject, and audience claims from the
        presented JWT.

        - `type: optional "federated_identity_actor"`

          default: federated_identity_actor

        - `issuer: string`

        - `subject: string`

        - `audience: optional array of string`

        - `ip_address: optional string or null`

        - `user_agent: optional string or null`

      - `FederatedActor object`

        An external identity asserted by a trusted provider — a cloud-provider
        gateway or a customer-registered federation issuer — acting without an
        Anthropic-provisioned account or service account.

        - `type: optional "federated_actor"`

          default: federated_actor

        - `provider: Aws or Azure or Gcp or Oidc`

          - `Aws object`

            Asserting party: the AWS account the organization is bound to.

            - `type: optional "aws"`

              default: aws

            - `account_id: string`

            - `signed_principal: string`

              The AWS-signed ARN of the IAM principal that requested the token.

          - `Azure object`

            Asserting party: the Azure subscription the organization is bound to.

            - `type: optional "azure"`

              default: azure

            - `subscription_id: string`

          - `Gcp object`

            Asserting party: the GCP project the organization is bound to.

            - `type: optional "gcp"`

              default: gcp

            - `project_number: string`

          - `Oidc object`

            Asserting party: a customer-registered OIDC federation issuer.

            - `type: optional "oidc"`

              default: oidc

            - `issuer: optional string or null`

              The federation issuer's URL. Null when the presented credential failed verification.

        - `ip_address: optional string or null`

        - `subject: optional string or null`

          The provider's verified identifier for the caller; its form depends on the provider.

        - `user_agent: optional string or null`

      - `AttestedDeviceActor object`

        An attested mobile device authenticated via Apple App Attest.

        - `type: optional "attested_device_actor"`

          default: attested_device_actor

        - `external_client_id: string`

        - `kid_hash: string`

        - `ip_address: optional string or null`

        - `user_agent: optional string or null`

    - `admin_email: string`

      The email address of the new organization's initial administrator.

    - `parent_organization_id: string`

      The parent organization both organizations belong to, e.g. "parent_org_01HX...".

    - `id: optional string`

      Unique identifier for the activity e.g. 'activity_abcd1234'

    - `created_at: optional string`

      When this activity occurred.

      format: date-time

    - `created_organization_uuid: optional string or null`

      The UUID of the Claude Console organization that was created. Not set on events recorded before this field existed.

    - `organization_id: optional string or null`

      Organization ID this activity is associated with

    - `organization_uuid: optional string or null`

      Organization UUID where the activity occurred. Null when the activity is not tied to an organization (for example, login and logout events or calls to the Compliance API).

    - `created_organization_id: string`

      **Deprecated**

      The Claude Console organization that was created, e.g. "org_01HX...". Deprecated: use created_organization_uuid instead.

  - `PlatformPluginDirectorySubmissionCreated object`

    A plugin directory submission was created on the API platform. A plugin directory submission is a request to list a plugin in the public plugin directory.

    - `type: optional "platform_plugin_directory_submission_created"`

      default: platform_plugin_directory_submission_created

    - `actor: APIActor or UserActor or UnauthenticatedUserActor or 9 more`

      - `APIActor object`

        - `type: optional "api_actor"`

          default: api_actor

        - `api_key_id: string`

        - `ip_address: string`

        - `user_agent: string`

      - `UserActor object`

        - `type: optional "user_actor"`

          default: user_actor

        - `email_address: string`

          format: email

        - `ip_address: string`

        - `user_agent: string`

        - `user_id: string`

      - `UnauthenticatedUserActor object`

        - `type: optional "unauthenticated_user_actor"`

          default: unauthenticated_user_actor

        - `ip_address: string`

        - `user_agent: string`

        - `unauthenticated_email_address: optional string or null`

          format: email

      - `AnthropicActor object`

        - `type: optional "anthropic_actor"`

          default: anthropic_actor

        - `email_address: optional string or null`

          format: email

      - `SystemActor object`

        Automated background processing performed by Anthropic systems, acting
        without a user or customer credential.

        - `type: optional "system_actor"`

          default: system_actor

        - `service: optional string or null`

          Name of the automated process that performed the action, when known.

      - `AgentActor object`

        An agent acting under its own identity rather than a user's.

        - `type: optional "agent_actor"`

          default: agent_actor

        - `agent_id: string`

          The agent's ID, such as "cagt_01HX...".

      - `AdminAPIKeyActor object`

        - `type: optional "admin_api_key_actor"`

          default: admin_api_key_actor

        - `admin_api_key_id: string`

        - `ip_address: string`

        - `user_agent: string`

      - `ServiceAccountActor object`

        - `type: optional "service_account_actor"`

          default: service_account_actor

        - `ip_address: string`

        - `service_account_id: string`

        - `user_agent: string`

      - `ScimDirectorySyncActor object`

        - `type: optional "scim_directory_sync_actor"`

          default: scim_directory_sync_actor

        - `directory_id: string`

        - `workos_event_id: string`

        - `idp_connection_type: optional string or null`

      - `FederatedIdentityActor object`

        A federated external workload authenticated via a verified OIDC token.

        Carries the verified issuer, subject, and audience claims from the
        presented JWT.

        - `type: optional "federated_identity_actor"`

          default: federated_identity_actor

        - `issuer: string`

        - `subject: string`

        - `audience: optional array of string`

        - `ip_address: optional string or null`

        - `user_agent: optional string or null`

      - `FederatedActor object`

        An external identity asserted by a trusted provider — a cloud-provider
        gateway or a customer-registered federation issuer — acting without an
        Anthropic-provisioned account or service account.

        - `type: optional "federated_actor"`

          default: federated_actor

        - `provider: Aws or Azure or Gcp or Oidc`

          - `Aws object`

            Asserting party: the AWS account the organization is bound to.

            - `type: optional "aws"`

              default: aws

            - `account_id: string`

            - `signed_principal: string`

              The AWS-signed ARN of the IAM principal that requested the token.

          - `Azure object`

            Asserting party: the Azure subscription the organization is bound to.

            - `type: optional "azure"`

              default: azure

            - `subscription_id: string`

          - `Gcp object`

            Asserting party: the GCP project the organization is bound to.

            - `type: optional "gcp"`

              default: gcp

            - `project_number: string`

          - `Oidc object`

            Asserting party: a customer-registered OIDC federation issuer.

            - `type: optional "oidc"`

              default: oidc

            - `issuer: optional string or null`

              The federation issuer's URL. Null when the presented credential failed verification.

        - `ip_address: optional string or null`

        - `subject: optional string or null`

          The provider's verified identifier for the caller; its form depends on the provider.

        - `user_agent: optional string or null`

      - `AttestedDeviceActor object`

        An attested mobile device authenticated via Apple App Attest.

        - `type: optional "attested_device_actor"`

          default: attested_device_actor

        - `external_client_id: string`

        - `kid_hash: string`

        - `ip_address: optional string or null`

        - `user_agent: optional string or null`

    - `plugin_name: string`

      The name of the plugin being submitted.

    - `submission_id: string`

      The submission that was created, e.g. "psub_01HX...".

    - `id: optional string`

      Unique identifier for the activity e.g. 'activity_abcd1234'

    - `created_at: optional string`

      When this activity occurred.

      format: date-time

    - `organization_id: optional string or null`

      Organization ID this activity is associated with

    - `organization_uuid: optional string or null`

      Organization UUID where the activity occurred. Null when the activity is not tied to an organization (for example, login and logout events or calls to the Compliance API).

  - `PlatformPluginDirectorySubmissionDeleted object`

    A plugin directory submission was deleted on the API platform.

    - `type: optional "platform_plugin_directory_submission_deleted"`

      default: platform_plugin_directory_submission_deleted

    - `actor: APIActor or UserActor or UnauthenticatedUserActor or 9 more`

      - `APIActor object`

        - `type: optional "api_actor"`

          default: api_actor

        - `api_key_id: string`

        - `ip_address: string`

        - `user_agent: string`

      - `UserActor object`

        - `type: optional "user_actor"`

          default: user_actor

        - `email_address: string`

          format: email

        - `ip_address: string`

        - `user_agent: string`

        - `user_id: string`

      - `UnauthenticatedUserActor object`

        - `type: optional "unauthenticated_user_actor"`

          default: unauthenticated_user_actor

        - `ip_address: string`

        - `user_agent: string`

        - `unauthenticated_email_address: optional string or null`

          format: email

      - `AnthropicActor object`

        - `type: optional "anthropic_actor"`

          default: anthropic_actor

        - `email_address: optional string or null`

          format: email

      - `SystemActor object`

        Automated background processing performed by Anthropic systems, acting
        without a user or customer credential.

        - `type: optional "system_actor"`

          default: system_actor

        - `service: optional string or null`

          Name of the automated process that performed the action, when known.

      - `AgentActor object`

        An agent acting under its own identity rather than a user's.

        - `type: optional "agent_actor"`

          default: agent_actor

        - `agent_id: string`

          The agent's ID, such as "cagt_01HX...".

      - `AdminAPIKeyActor object`

        - `type: optional "admin_api_key_actor"`

          default: admin_api_key_actor

        - `admin_api_key_id: string`

        - `ip_address: string`

        - `user_agent: string`

      - `ServiceAccountActor object`

        - `type: optional "service_account_actor"`

          default: service_account_actor

        - `ip_address: string`

        - `service_account_id: string`

        - `user_agent: string`

      - `ScimDirectorySyncActor object`

        - `type: optional "scim_directory_sync_actor"`

          default: scim_directory_sync_actor

        - `directory_id: string`

        - `workos_event_id: string`

        - `idp_connection_type: optional string or null`

      - `FederatedIdentityActor object`

        A federated external workload authenticated via a verified OIDC token.

        Carries the verified issuer, subject, and audience claims from the
        presented JWT.

        - `type: optional "federated_identity_actor"`

          default: federated_identity_actor

        - `issuer: string`

        - `subject: string`

        - `audience: optional array of string`

        - `ip_address: optional string or null`

        - `user_agent: optional string or null`

      - `FederatedActor object`

        An external identity asserted by a trusted provider — a cloud-provider
        gateway or a customer-registered federation issuer — acting without an
        Anthropic-provisioned account or service account.

        - `type: optional "federated_actor"`

          default: federated_actor

        - `provider: Aws or Azure or Gcp or Oidc`

          - `Aws object`

            Asserting party: the AWS account the organization is bound to.

            - `type: optional "aws"`

              default: aws

            - `account_id: string`

            - `signed_principal: string`

              The AWS-signed ARN of the IAM principal that requested the token.

          - `Azure object`

            Asserting party: the Azure subscription the organization is bound to.

            - `type: optional "azure"`

              default: azure

            - `subscription_id: string`

          - `Gcp object`

            Asserting party: the GCP project the organization is bound to.

            - `type: optional "gcp"`

              default: gcp

            - `project_number: string`

          - `Oidc object`

            Asserting party: a customer-registered OIDC federation issuer.

            - `type: optional "oidc"`

              default: oidc

            - `issuer: optional string or null`

              The federation issuer's URL. Null when the presented credential failed verification.

        - `ip_address: optional string or null`

        - `subject: optional string or null`

          The provider's verified identifier for the caller; its form depends on the provider.

        - `user_agent: optional string or null`

      - `AttestedDeviceActor object`

        An attested mobile device authenticated via Apple App Attest.

        - `type: optional "attested_device_actor"`

          default: attested_device_actor

        - `external_client_id: string`

        - `kid_hash: string`

        - `ip_address: optional string or null`

        - `user_agent: optional string or null`

    - `submission_id: string`

      The submission that was deleted, e.g. "psub_01HX...".

    - `id: optional string`

      Unique identifier for the activity e.g. 'activity_abcd1234'

    - `created_at: optional string`

      When this activity occurred.

      format: date-time

    - `organization_id: optional string or null`

      Organization ID this activity is associated with

    - `organization_uuid: optional string or null`

      Organization UUID where the activity occurred. Null when the activity is not tied to an organization (for example, login and logout events or calls to the Compliance API).

  - `PlatformPluginDirectorySubmissionUpdated object`

    A plugin directory submission was updated on the API platform.

    - `type: optional "platform_plugin_directory_submission_updated"`

      default: platform_plugin_directory_submission_updated

    - `actor: APIActor or UserActor or UnauthenticatedUserActor or 9 more`

      - `APIActor object`

        - `type: optional "api_actor"`

          default: api_actor

        - `api_key_id: string`

        - `ip_address: string`

        - `user_agent: string`

      - `UserActor object`

        - `type: optional "user_actor"`

          default: user_actor

        - `email_address: string`

          format: email

        - `ip_address: string`

        - `user_agent: string`

        - `user_id: string`

      - `UnauthenticatedUserActor object`

        - `type: optional "unauthenticated_user_actor"`

          default: unauthenticated_user_actor

        - `ip_address: string`

        - `user_agent: string`

        - `unauthenticated_email_address: optional string or null`

          format: email

      - `AnthropicActor object`

        - `type: optional "anthropic_actor"`

          default: anthropic_actor

        - `email_address: optional string or null`

          format: email

      - `SystemActor object`

        Automated background processing performed by Anthropic systems, acting
        without a user or customer credential.

        - `type: optional "system_actor"`

          default: system_actor

        - `service: optional string or null`

          Name of the automated process that performed the action, when known.

      - `AgentActor object`

        An agent acting under its own identity rather than a user's.

        - `type: optional "agent_actor"`

          default: agent_actor

        - `agent_id: string`

          The agent's ID, such as "cagt_01HX...".

      - `AdminAPIKeyActor object`

        - `type: optional "admin_api_key_actor"`

          default: admin_api_key_actor

        - `admin_api_key_id: string`

        - `ip_address: string`

        - `user_agent: string`

      - `ServiceAccountActor object`

        - `type: optional "service_account_actor"`

          default: service_account_actor

        - `ip_address: string`

        - `service_account_id: string`

        - `user_agent: string`

      - `ScimDirectorySyncActor object`

        - `type: optional "scim_directory_sync_actor"`

          default: scim_directory_sync_actor

        - `directory_id: string`

        - `workos_event_id: string`

        - `idp_connection_type: optional string or null`

      - `FederatedIdentityActor object`

        A federated external workload authenticated via a verified OIDC token.

        Carries the verified issuer, subject, and audience claims from the
        presented JWT.

        - `type: optional "federated_identity_actor"`

          default: federated_identity_actor

        - `issuer: string`

        - `subject: string`

        - `audience: optional array of string`

        - `ip_address: optional string or null`

        - `user_agent: optional string or null`

      - `FederatedActor object`

        An external identity asserted by a trusted provider — a cloud-provider
        gateway or a customer-registered federation issuer — acting without an
        Anthropic-provisioned account or service account.

        - `type: optional "federated_actor"`

          default: federated_actor

        - `provider: Aws or Azure or Gcp or Oidc`

          - `Aws object`

            Asserting party: the AWS account the organization is bound to.

            - `type: optional "aws"`

              default: aws

            - `account_id: string`

            - `signed_principal: string`

              The AWS-signed ARN of the IAM principal that requested the token.

          - `Azure object`

            Asserting party: the Azure subscription the organization is bound to.

            - `type: optional "azure"`

              default: azure

            - `subscription_id: string`

          - `Gcp object`

            Asserting party: the GCP project the organization is bound to.

            - `type: optional "gcp"`

              default: gcp

            - `project_number: string`

          - `Oidc object`

            Asserting party: a customer-registered OIDC federation issuer.

            - `type: optional "oidc"`

              default: oidc

            - `issuer: optional string or null`

              The federation issuer's URL. Null when the presented credential failed verification.

        - `ip_address: optional string or null`

        - `subject: optional string or null`

          The provider's verified identifier for the caller; its form depends on the provider.

        - `user_agent: optional string or null`

      - `AttestedDeviceActor object`

        An attested mobile device authenticated via Apple App Attest.

        - `type: optional "attested_device_actor"`

          default: attested_device_actor

        - `external_client_id: string`

        - `kid_hash: string`

        - `ip_address: optional string or null`

        - `user_agent: optional string or null`

    - `status: string`

      The submission's status after the update.

    - `submission_id: string`

      The submission that was updated, e.g. "psub_01HX...".

    - `id: optional string`

      Unique identifier for the activity e.g. 'activity_abcd1234'

    - `created_at: optional string`

      When this activity occurred.

      format: date-time

    - `organization_id: optional string or null`

      Organization ID this activity is associated with

    - `organization_uuid: optional string or null`

      Organization UUID where the activity occurred. Null when the activity is not tied to an organization (for example, login and logout events or calls to the Compliance API).

  - `PlatformPrepaidCreditsPurchased object`

    Prepaid credits were purchased for the organization.

    - `type: optional "platform_prepaid_credits_purchased"`

      default: platform_prepaid_credits_purchased

    - `actor: APIActor or UserActor or UnauthenticatedUserActor or 9 more`

      - `APIActor object`

        - `type: optional "api_actor"`

          default: api_actor

        - `api_key_id: string`

        - `ip_address: string`

        - `user_agent: string`

      - `UserActor object`

        - `type: optional "user_actor"`

          default: user_actor

        - `email_address: string`

          format: email

        - `ip_address: string`

        - `user_agent: string`

        - `user_id: string`

      - `UnauthenticatedUserActor object`

        - `type: optional "unauthenticated_user_actor"`

          default: unauthenticated_user_actor

        - `ip_address: string`

        - `user_agent: string`

        - `unauthenticated_email_address: optional string or null`

          format: email

      - `AnthropicActor object`

        - `type: optional "anthropic_actor"`

          default: anthropic_actor

        - `email_address: optional string or null`

          format: email

      - `SystemActor object`

        Automated background processing performed by Anthropic systems, acting
        without a user or customer credential.

        - `type: optional "system_actor"`

          default: system_actor

        - `service: optional string or null`

          Name of the automated process that performed the action, when known.

      - `AgentActor object`

        An agent acting under its own identity rather than a user's.

        - `type: optional "agent_actor"`

          default: agent_actor

        - `agent_id: string`

          The agent's ID, such as "cagt_01HX...".

      - `AdminAPIKeyActor object`

        - `type: optional "admin_api_key_actor"`

          default: admin_api_key_actor

        - `admin_api_key_id: string`

        - `ip_address: string`

        - `user_agent: string`

      - `ServiceAccountActor object`

        - `type: optional "service_account_actor"`

          default: service_account_actor

        - `ip_address: string`

        - `service_account_id: string`

        - `user_agent: string`

      - `ScimDirectorySyncActor object`

        - `type: optional "scim_directory_sync_actor"`

          default: scim_directory_sync_actor

        - `directory_id: string`

        - `workos_event_id: string`

        - `idp_connection_type: optional string or null`

      - `FederatedIdentityActor object`

        A federated external workload authenticated via a verified OIDC token.

        Carries the verified issuer, subject, and audience claims from the
        presented JWT.

        - `type: optional "federated_identity_actor"`

          default: federated_identity_actor

        - `issuer: string`

        - `subject: string`

        - `audience: optional array of string`

        - `ip_address: optional string or null`

        - `user_agent: optional string or null`

      - `FederatedActor object`

        An external identity asserted by a trusted provider — a cloud-provider
        gateway or a customer-registered federation issuer — acting without an
        Anthropic-provisioned account or service account.

        - `type: optional "federated_actor"`

          default: federated_actor

        - `provider: Aws or Azure or Gcp or Oidc`

          - `Aws object`

            Asserting party: the AWS account the organization is bound to.

            - `type: optional "aws"`

              default: aws

            - `account_id: string`

            - `signed_principal: string`

              The AWS-signed ARN of the IAM principal that requested the token.

          - `Azure object`

            Asserting party: the Azure subscription the organization is bound to.

            - `type: optional "azure"`

              default: azure

            - `subscription_id: string`

          - `Gcp object`

            Asserting party: the GCP project the organization is bound to.

            - `type: optional "gcp"`

              default: gcp

            - `project_number: string`

          - `Oidc object`

            Asserting party: a customer-registered OIDC federation issuer.

            - `type: optional "oidc"`

              default: oidc

            - `issuer: optional string or null`

              The federation issuer's URL. Null when the presented credential failed verification.

        - `ip_address: optional string or null`

        - `subject: optional string or null`

          The provider's verified identifier for the caller; its form depends on the provider.

        - `user_agent: optional string or null`

      - `AttestedDeviceActor object`

        An attested mobile device authenticated via Apple App Attest.

        - `type: optional "attested_device_actor"`

          default: attested_device_actor

        - `external_client_id: string`

        - `kid_hash: string`

        - `ip_address: optional string or null`

        - `user_agent: optional string or null`

    - `amount_minor_units: number`

      The amount of credit granted by this purchase, in the smallest unit of `currency` (for example, cents when `currency` is "USD").

    - `currency: string`

      ISO 4217 currency code for the purchase, for example "USD".

    - `purchase_path: "api_credits" or "unspecified" or "usage_credits"`

      Which kind of credit was purchased: `api_credits` for API Console prepaid credits, or `usage_credits` for extra usage credits on a subscription plan.

      - `"api_credits"`

      - `"unspecified"`

      - `"usage_credits"`

    - `id: optional string`

      Unique identifier for the activity e.g. 'activity_abcd1234'

    - `bundle_id: optional string or null`

      The predefined credit bundle that was purchased, when the purchase was of a bundle rather than a custom amount.

    - `created_at: optional string`

      When this activity occurred.

      format: date-time

    - `organization_id: optional string or null`

      Organization ID this activity is associated with

    - `organization_uuid: optional string or null`

      Organization UUID where the activity occurred. Null when the activity is not tied to an organization (for example, login and logout events or calls to the Compliance API).

    - `purchase_id: optional string or null`

      The purchase that was paid, e.g. "cpur_01HX...".

  - `PlatformServiceAccountArchived object`

    A service account was archived.

    - `type: optional "platform_service_account_archived"`

      default: platform_service_account_archived

    - `actor: APIActor or UserActor or UnauthenticatedUserActor or 9 more`

      - `APIActor object`

        - `type: optional "api_actor"`

          default: api_actor

        - `api_key_id: string`

        - `ip_address: string`

        - `user_agent: string`

      - `UserActor object`

        - `type: optional "user_actor"`

          default: user_actor

        - `email_address: string`

          format: email

        - `ip_address: string`

        - `user_agent: string`

        - `user_id: string`

      - `UnauthenticatedUserActor object`

        - `type: optional "unauthenticated_user_actor"`

          default: unauthenticated_user_actor

        - `ip_address: string`

        - `user_agent: string`

        - `unauthenticated_email_address: optional string or null`

          format: email

      - `AnthropicActor object`

        - `type: optional "anthropic_actor"`

          default: anthropic_actor

        - `email_address: optional string or null`

          format: email

      - `SystemActor object`

        Automated background processing performed by Anthropic systems, acting
        without a user or customer credential.

        - `type: optional "system_actor"`

          default: system_actor

        - `service: optional string or null`

          Name of the automated process that performed the action, when known.

      - `AgentActor object`

        An agent acting under its own identity rather than a user's.

        - `type: optional "agent_actor"`

          default: agent_actor

        - `agent_id: string`

          The agent's ID, such as "cagt_01HX...".

      - `AdminAPIKeyActor object`

        - `type: optional "admin_api_key_actor"`

          default: admin_api_key_actor

        - `admin_api_key_id: string`

        - `ip_address: string`

        - `user_agent: string`

      - `ServiceAccountActor object`

        - `type: optional "service_account_actor"`

          default: service_account_actor

        - `ip_address: string`

        - `service_account_id: string`

        - `user_agent: string`

      - `ScimDirectorySyncActor object`

        - `type: optional "scim_directory_sync_actor"`

          default: scim_directory_sync_actor

        - `directory_id: string`

        - `workos_event_id: string`

        - `idp_connection_type: optional string or null`

      - `FederatedIdentityActor object`

        A federated external workload authenticated via a verified OIDC token.

        Carries the verified issuer, subject, and audience claims from the
        presented JWT.

        - `type: optional "federated_identity_actor"`

          default: federated_identity_actor

        - `issuer: string`

        - `subject: string`

        - `audience: optional array of string`

        - `ip_address: optional string or null`

        - `user_agent: optional string or null`

      - `FederatedActor object`

        An external identity asserted by a trusted provider — a cloud-provider
        gateway or a customer-registered federation issuer — acting without an
        Anthropic-provisioned account or service account.

        - `type: optional "federated_actor"`

          default: federated_actor

        - `provider: Aws or Azure or Gcp or Oidc`

          - `Aws object`

            Asserting party: the AWS account the organization is bound to.

            - `type: optional "aws"`

              default: aws

            - `account_id: string`

            - `signed_principal: string`

              The AWS-signed ARN of the IAM principal that requested the token.

          - `Azure object`

            Asserting party: the Azure subscription the organization is bound to.

            - `type: optional "azure"`

              default: azure

            - `subscription_id: string`

          - `Gcp object`

            Asserting party: the GCP project the organization is bound to.

            - `type: optional "gcp"`

              default: gcp

            - `project_number: string`

          - `Oidc object`

            Asserting party: a customer-registered OIDC federation issuer.

            - `type: optional "oidc"`

              default: oidc

            - `issuer: optional string or null`

              The federation issuer's URL. Null when the presented credential failed verification.

        - `ip_address: optional string or null`

        - `subject: optional string or null`

          The provider's verified identifier for the caller; its form depends on the provider.

        - `user_agent: optional string or null`

      - `AttestedDeviceActor object`

        An attested mobile device authenticated via Apple App Attest.

        - `type: optional "attested_device_actor"`

          default: attested_device_actor

        - `external_client_id: string`

        - `kid_hash: string`

        - `ip_address: optional string or null`

        - `user_agent: optional string or null`

    - `service_account_id: string`

      Tagged ID of the archived service account

    - `id: optional string`

      Unique identifier for the activity e.g. 'activity_abcd1234'

    - `created_at: optional string`

      When this activity occurred.

      format: date-time

    - `organization_id: optional string or null`

      Organization ID this activity is associated with

    - `organization_uuid: optional string or null`

      Organization UUID where the activity occurred. Null when the activity is not tied to an organization (for example, login and logout events or calls to the Compliance API).

  - `PlatformServiceAccountCreated object`

    A service account was created.

    - `type: optional "platform_service_account_created"`

      default: platform_service_account_created

    - `actor: APIActor or UserActor or UnauthenticatedUserActor or 9 more`

      - `APIActor object`

        - `type: optional "api_actor"`

          default: api_actor

        - `api_key_id: string`

        - `ip_address: string`

        - `user_agent: string`

      - `UserActor object`

        - `type: optional "user_actor"`

          default: user_actor

        - `email_address: string`

          format: email

        - `ip_address: string`

        - `user_agent: string`

        - `user_id: string`

      - `UnauthenticatedUserActor object`

        - `type: optional "unauthenticated_user_actor"`

          default: unauthenticated_user_actor

        - `ip_address: string`

        - `user_agent: string`

        - `unauthenticated_email_address: optional string or null`

          format: email

      - `AnthropicActor object`

        - `type: optional "anthropic_actor"`

          default: anthropic_actor

        - `email_address: optional string or null`

          format: email

      - `SystemActor object`

        Automated background processing performed by Anthropic systems, acting
        without a user or customer credential.

        - `type: optional "system_actor"`

          default: system_actor

        - `service: optional string or null`

          Name of the automated process that performed the action, when known.

      - `AgentActor object`

        An agent acting under its own identity rather than a user's.

        - `type: optional "agent_actor"`

          default: agent_actor

        - `agent_id: string`

          The agent's ID, such as "cagt_01HX...".

      - `AdminAPIKeyActor object`

        - `type: optional "admin_api_key_actor"`

          default: admin_api_key_actor

        - `admin_api_key_id: string`

        - `ip_address: string`

        - `user_agent: string`

      - `ServiceAccountActor object`

        - `type: optional "service_account_actor"`

          default: service_account_actor

        - `ip_address: string`

        - `service_account_id: string`

        - `user_agent: string`

      - `ScimDirectorySyncActor object`

        - `type: optional "scim_directory_sync_actor"`

          default: scim_directory_sync_actor

        - `directory_id: string`

        - `workos_event_id: string`

        - `idp_connection_type: optional string or null`

      - `FederatedIdentityActor object`

        A federated external workload authenticated via a verified OIDC token.

        Carries the verified issuer, subject, and audience claims from the
        presented JWT.

        - `type: optional "federated_identity_actor"`

          default: federated_identity_actor

        - `issuer: string`

        - `subject: string`

        - `audience: optional array of string`

        - `ip_address: optional string or null`

        - `user_agent: optional string or null`

      - `FederatedActor object`

        An external identity asserted by a trusted provider — a cloud-provider
        gateway or a customer-registered federation issuer — acting without an
        Anthropic-provisioned account or service account.

        - `type: optional "federated_actor"`

          default: federated_actor

        - `provider: Aws or Azure or Gcp or Oidc`

          - `Aws object`

            Asserting party: the AWS account the organization is bound to.

            - `type: optional "aws"`

              default: aws

            - `account_id: string`

            - `signed_principal: string`

              The AWS-signed ARN of the IAM principal that requested the token.

          - `Azure object`

            Asserting party: the Azure subscription the organization is bound to.

            - `type: optional "azure"`

              default: azure

            - `subscription_id: string`

          - `Gcp object`

            Asserting party: the GCP project the organization is bound to.

            - `type: optional "gcp"`

              default: gcp

            - `project_number: string`

          - `Oidc object`

            Asserting party: a customer-registered OIDC federation issuer.

            - `type: optional "oidc"`

              default: oidc

            - `issuer: optional string or null`

              The federation issuer's URL. Null when the presented credential failed verification.

        - `ip_address: optional string or null`

        - `subject: optional string or null`

          The provider's verified identifier for the caller; its form depends on the provider.

        - `user_agent: optional string or null`

      - `AttestedDeviceActor object`

        An attested mobile device authenticated via Apple App Attest.

        - `type: optional "attested_device_actor"`

          default: attested_device_actor

        - `external_client_id: string`

        - `kid_hash: string`

        - `ip_address: optional string or null`

        - `user_agent: optional string or null`

    - `organization_role: string`

      Organization role the service account was created with — typically "admin" or "developer". A role this service does not recognize is recorded verbatim.

    - `service_account_id: string`

      Tagged ID of the created service account, e.g. "svac_..."

    - `id: optional string`

      Unique identifier for the activity e.g. 'activity_abcd1234'

    - `created_at: optional string`

      When this activity occurred.

      format: date-time

    - `organization_id: optional string or null`

      Organization ID this activity is associated with

    - `organization_uuid: optional string or null`

      Organization UUID where the activity occurred. Null when the activity is not tied to an organization (for example, login and logout events or calls to the Compliance API).

  - `PlatformServiceAccountUpdated object`

    A service account was updated.

    - `type: optional "platform_service_account_updated"`

      default: platform_service_account_updated

    - `actor: APIActor or UserActor or UnauthenticatedUserActor or 9 more`

      - `APIActor object`

        - `type: optional "api_actor"`

          default: api_actor

        - `api_key_id: string`

        - `ip_address: string`

        - `user_agent: string`

      - `UserActor object`

        - `type: optional "user_actor"`

          default: user_actor

        - `email_address: string`

          format: email

        - `ip_address: string`

        - `user_agent: string`

        - `user_id: string`

      - `UnauthenticatedUserActor object`

        - `type: optional "unauthenticated_user_actor"`

          default: unauthenticated_user_actor

        - `ip_address: string`

        - `user_agent: string`

        - `unauthenticated_email_address: optional string or null`

          format: email

      - `AnthropicActor object`

        - `type: optional "anthropic_actor"`

          default: anthropic_actor

        - `email_address: optional string or null`

          format: email

      - `SystemActor object`

        Automated background processing performed by Anthropic systems, acting
        without a user or customer credential.

        - `type: optional "system_actor"`

          default: system_actor

        - `service: optional string or null`

          Name of the automated process that performed the action, when known.

      - `AgentActor object`

        An agent acting under its own identity rather than a user's.

        - `type: optional "agent_actor"`

          default: agent_actor

        - `agent_id: string`

          The agent's ID, such as "cagt_01HX...".

      - `AdminAPIKeyActor object`

        - `type: optional "admin_api_key_actor"`

          default: admin_api_key_actor

        - `admin_api_key_id: string`

        - `ip_address: string`

        - `user_agent: string`

      - `ServiceAccountActor object`

        - `type: optional "service_account_actor"`

          default: service_account_actor

        - `ip_address: string`

        - `service_account_id: string`

        - `user_agent: string`

      - `ScimDirectorySyncActor object`

        - `type: optional "scim_directory_sync_actor"`

          default: scim_directory_sync_actor

        - `directory_id: string`

        - `workos_event_id: string`

        - `idp_connection_type: optional string or null`

      - `FederatedIdentityActor object`

        A federated external workload authenticated via a verified OIDC token.

        Carries the verified issuer, subject, and audience claims from the
        presented JWT.

        - `type: optional "federated_identity_actor"`

          default: federated_identity_actor

        - `issuer: string`

        - `subject: string`

        - `audience: optional array of string`

        - `ip_address: optional string or null`

        - `user_agent: optional string or null`

      - `FederatedActor object`

        An external identity asserted by a trusted provider — a cloud-provider
        gateway or a customer-registered federation issuer — acting without an
        Anthropic-provisioned account or service account.

        - `type: optional "federated_actor"`

          default: federated_actor

        - `provider: Aws or Azure or Gcp or Oidc`

          - `Aws object`

            Asserting party: the AWS account the organization is bound to.

            - `type: optional "aws"`

              default: aws

            - `account_id: string`

            - `signed_principal: string`

              The AWS-signed ARN of the IAM principal that requested the token.

          - `Azure object`

            Asserting party: the Azure subscription the organization is bound to.

            - `type: optional "azure"`

              default: azure

            - `subscription_id: string`

          - `Gcp object`

            Asserting party: the GCP project the organization is bound to.

            - `type: optional "gcp"`

              default: gcp

            - `project_number: string`

          - `Oidc object`

            Asserting party: a customer-registered OIDC federation issuer.

            - `type: optional "oidc"`

              default: oidc

            - `issuer: optional string or null`

              The federation issuer's URL. Null when the presented credential failed verification.

        - `ip_address: optional string or null`

        - `subject: optional string or null`

          The provider's verified identifier for the caller; its form depends on the provider.

        - `user_agent: optional string or null`

      - `AttestedDeviceActor object`

        An attested mobile device authenticated via Apple App Attest.

        - `type: optional "attested_device_actor"`

          default: attested_device_actor

        - `external_client_id: string`

        - `kid_hash: string`

        - `ip_address: optional string or null`

        - `user_agent: optional string or null`

    - `service_account_id: string`

      Tagged ID of the updated service account

    - `id: optional string`

      Unique identifier for the activity e.g. 'activity_abcd1234'

    - `created_at: optional string`

      When this activity occurred.

      format: date-time

    - `organization_id: optional string or null`

      Organization ID this activity is associated with

    - `organization_uuid: optional string or null`

      Organization UUID where the activity occurred. Null when the activity is not tied to an organization (for example, login and logout events or calls to the Compliance API).

    - `updates: optional array of object`

      The field-level changes applied in this update

      - `type: "description" or "organization_role" or "unspecified"`

        The service account field that changed

        - `"description"`

        - `"organization_role"`

        - `"unspecified"`

      - `current_value: string`

        Field value immediately after this change

      - `previous_value: string`

        Field value immediately before this change

  - `PlatformServiceAccountWorkspaceMemberAdded object`

    A service account was added as a member of a workspace.

    - `type: optional "platform_service_account_workspace_member_added"`

      default: platform_service_account_workspace_member_added

    - `actor: APIActor or UserActor or UnauthenticatedUserActor or 9 more`

      - `APIActor object`

        - `type: optional "api_actor"`

          default: api_actor

        - `api_key_id: string`

        - `ip_address: string`

        - `user_agent: string`

      - `UserActor object`

        - `type: optional "user_actor"`

          default: user_actor

        - `email_address: string`

          format: email

        - `ip_address: string`

        - `user_agent: string`

        - `user_id: string`

      - `UnauthenticatedUserActor object`

        - `type: optional "unauthenticated_user_actor"`

          default: unauthenticated_user_actor

        - `ip_address: string`

        - `user_agent: string`

        - `unauthenticated_email_address: optional string or null`

          format: email

      - `AnthropicActor object`

        - `type: optional "anthropic_actor"`

          default: anthropic_actor

        - `email_address: optional string or null`

          format: email

      - `SystemActor object`

        Automated background processing performed by Anthropic systems, acting
        without a user or customer credential.

        - `type: optional "system_actor"`

          default: system_actor

        - `service: optional string or null`

          Name of the automated process that performed the action, when known.

      - `AgentActor object`

        An agent acting under its own identity rather than a user's.

        - `type: optional "agent_actor"`

          default: agent_actor

        - `agent_id: string`

          The agent's ID, such as "cagt_01HX...".

      - `AdminAPIKeyActor object`

        - `type: optional "admin_api_key_actor"`

          default: admin_api_key_actor

        - `admin_api_key_id: string`

        - `ip_address: string`

        - `user_agent: string`

      - `ServiceAccountActor object`

        - `type: optional "service_account_actor"`

          default: service_account_actor

        - `ip_address: string`

        - `service_account_id: string`

        - `user_agent: string`

      - `ScimDirectorySyncActor object`

        - `type: optional "scim_directory_sync_actor"`

          default: scim_directory_sync_actor

        - `directory_id: string`

        - `workos_event_id: string`

        - `idp_connection_type: optional string or null`

      - `FederatedIdentityActor object`

        A federated external workload authenticated via a verified OIDC token.

        Carries the verified issuer, subject, and audience claims from the
        presented JWT.

        - `type: optional "federated_identity_actor"`

          default: federated_identity_actor

        - `issuer: string`

        - `subject: string`

        - `audience: optional array of string`

        - `ip_address: optional string or null`

        - `user_agent: optional string or null`

      - `FederatedActor object`

        An external identity asserted by a trusted provider — a cloud-provider
        gateway or a customer-registered federation issuer — acting without an
        Anthropic-provisioned account or service account.

        - `type: optional "federated_actor"`

          default: federated_actor

        - `provider: Aws or Azure or Gcp or Oidc`

          - `Aws object`

            Asserting party: the AWS account the organization is bound to.

            - `type: optional "aws"`

              default: aws

            - `account_id: string`

            - `signed_principal: string`

              The AWS-signed ARN of the IAM principal that requested the token.

          - `Azure object`

            Asserting party: the Azure subscription the organization is bound to.

            - `type: optional "azure"`

              default: azure

            - `subscription_id: string`

          - `Gcp object`

            Asserting party: the GCP project the organization is bound to.

            - `type: optional "gcp"`

              default: gcp

            - `project_number: string`

          - `Oidc object`

            Asserting party: a customer-registered OIDC federation issuer.

            - `type: optional "oidc"`

              default: oidc

            - `issuer: optional string or null`

              The federation issuer's URL. Null when the presented credential failed verification.

        - `ip_address: optional string or null`

        - `subject: optional string or null`

          The provider's verified identifier for the caller; its form depends on the provider.

        - `user_agent: optional string or null`

      - `AttestedDeviceActor object`

        An attested mobile device authenticated via Apple App Attest.

        - `type: optional "attested_device_actor"`

          default: attested_device_actor

        - `external_client_id: string`

        - `kid_hash: string`

        - `ip_address: optional string or null`

        - `user_agent: optional string or null`

    - `service_account_id: string`

      Tagged ID of the service account

    - `workspace_id: string`

      Tagged ID of the workspace

    - `id: optional string`

      Unique identifier for the activity e.g. 'activity_abcd1234'

    - `created_at: optional string`

      When this activity occurred.

      format: date-time

    - `organization_id: optional string or null`

      Organization ID this activity is associated with

    - `organization_uuid: optional string or null`

      Organization UUID where the activity occurred. Null when the activity is not tied to an organization (for example, login and logout events or calls to the Compliance API).

    - `workspace_role: optional string or null`

      Role the service account was given in the workspace, for example workspace_developer.

  - `PlatformServiceAccountWorkspaceMemberRemoved object`

    A service account was removed from a workspace.

    - `type: optional "platform_service_account_workspace_member_removed"`

      default: platform_service_account_workspace_member_removed

    - `actor: APIActor or UserActor or UnauthenticatedUserActor or 9 more`

      - `APIActor object`

        - `type: optional "api_actor"`

          default: api_actor

        - `api_key_id: string`

        - `ip_address: string`

        - `user_agent: string`

      - `UserActor object`

        - `type: optional "user_actor"`

          default: user_actor

        - `email_address: string`

          format: email

        - `ip_address: string`

        - `user_agent: string`

        - `user_id: string`

      - `UnauthenticatedUserActor object`

        - `type: optional "unauthenticated_user_actor"`

          default: unauthenticated_user_actor

        - `ip_address: string`

        - `user_agent: string`

        - `unauthenticated_email_address: optional string or null`

          format: email

      - `AnthropicActor object`

        - `type: optional "anthropic_actor"`

          default: anthropic_actor

        - `email_address: optional string or null`

          format: email

      - `SystemActor object`

        Automated background processing performed by Anthropic systems, acting
        without a user or customer credential.

        - `type: optional "system_actor"`

          default: system_actor

        - `service: optional string or null`

          Name of the automated process that performed the action, when known.

      - `AgentActor object`

        An agent acting under its own identity rather than a user's.

        - `type: optional "agent_actor"`

          default: agent_actor

        - `agent_id: string`

          The agent's ID, such as "cagt_01HX...".

      - `AdminAPIKeyActor object`

        - `type: optional "admin_api_key_actor"`

          default: admin_api_key_actor

        - `admin_api_key_id: string`

        - `ip_address: string`

        - `user_agent: string`

      - `ServiceAccountActor object`

        - `type: optional "service_account_actor"`

          default: service_account_actor

        - `ip_address: string`

        - `service_account_id: string`

        - `user_agent: string`

      - `ScimDirectorySyncActor object`

        - `type: optional "scim_directory_sync_actor"`

          default: scim_directory_sync_actor

        - `directory_id: string`

        - `workos_event_id: string`

        - `idp_connection_type: optional string or null`

      - `FederatedIdentityActor object`

        A federated external workload authenticated via a verified OIDC token.

        Carries the verified issuer, subject, and audience claims from the
        presented JWT.

        - `type: optional "federated_identity_actor"`

          default: federated_identity_actor

        - `issuer: string`

        - `subject: string`

        - `audience: optional array of string`

        - `ip_address: optional string or null`

        - `user_agent: optional string or null`

      - `FederatedActor object`

        An external identity asserted by a trusted provider — a cloud-provider
        gateway or a customer-registered federation issuer — acting without an
        Anthropic-provisioned account or service account.

        - `type: optional "federated_actor"`

          default: federated_actor

        - `provider: Aws or Azure or Gcp or Oidc`

          - `Aws object`

            Asserting party: the AWS account the organization is bound to.

            - `type: optional "aws"`

              default: aws

            - `account_id: string`

            - `signed_principal: string`

              The AWS-signed ARN of the IAM principal that requested the token.

          - `Azure object`

            Asserting party: the Azure subscription the organization is bound to.

            - `type: optional "azure"`

              default: azure

            - `subscription_id: string`

          - `Gcp object`

            Asserting party: the GCP project the organization is bound to.

            - `type: optional "gcp"`

              default: gcp

            - `project_number: string`

          - `Oidc object`

            Asserting party: a customer-registered OIDC federation issuer.

            - `type: optional "oidc"`

              default: oidc

            - `issuer: optional string or null`

              The federation issuer's URL. Null when the presented credential failed verification.

        - `ip_address: optional string or null`

        - `subject: optional string or null`

          The provider's verified identifier for the caller; its form depends on the provider.

        - `user_agent: optional string or null`

      - `AttestedDeviceActor object`

        An attested mobile device authenticated via Apple App Attest.

        - `type: optional "attested_device_actor"`

          default: attested_device_actor

        - `external_client_id: string`

        - `kid_hash: string`

        - `ip_address: optional string or null`

        - `user_agent: optional string or null`

    - `service_account_id: string`

      Tagged ID of the service account

    - `workspace_id: string`

      Tagged ID of the workspace

    - `id: optional string`

      Unique identifier for the activity e.g. 'activity_abcd1234'

    - `created_at: optional string`

      When this activity occurred.

      format: date-time

    - `organization_id: optional string or null`

      Organization ID this activity is associated with

    - `organization_uuid: optional string or null`

      Organization UUID where the activity occurred. Null when the activity is not tied to an organization (for example, login and logout events or calls to the Compliance API).

  - `PlatformServiceAccountWorkspaceMemberUpdated object`

    A service account's workspace membership role was updated.

    - `type: optional "platform_service_account_workspace_member_updated"`

      default: platform_service_account_workspace_member_updated

    - `actor: APIActor or UserActor or UnauthenticatedUserActor or 9 more`

      - `APIActor object`

        - `type: optional "api_actor"`

          default: api_actor

        - `api_key_id: string`

        - `ip_address: string`

        - `user_agent: string`

      - `UserActor object`

        - `type: optional "user_actor"`

          default: user_actor

        - `email_address: string`

          format: email

        - `ip_address: string`

        - `user_agent: string`

        - `user_id: string`

      - `UnauthenticatedUserActor object`

        - `type: optional "unauthenticated_user_actor"`

          default: unauthenticated_user_actor

        - `ip_address: string`

        - `user_agent: string`

        - `unauthenticated_email_address: optional string or null`

          format: email

      - `AnthropicActor object`

        - `type: optional "anthropic_actor"`

          default: anthropic_actor

        - `email_address: optional string or null`

          format: email

      - `SystemActor object`

        Automated background processing performed by Anthropic systems, acting
        without a user or customer credential.

        - `type: optional "system_actor"`

          default: system_actor

        - `service: optional string or null`

          Name of the automated process that performed the action, when known.

      - `AgentActor object`

        An agent acting under its own identity rather than a user's.

        - `type: optional "agent_actor"`

          default: agent_actor

        - `agent_id: string`

          The agent's ID, such as "cagt_01HX...".

      - `AdminAPIKeyActor object`

        - `type: optional "admin_api_key_actor"`

          default: admin_api_key_actor

        - `admin_api_key_id: string`

        - `ip_address: string`

        - `user_agent: string`

      - `ServiceAccountActor object`

        - `type: optional "service_account_actor"`

          default: service_account_actor

        - `ip_address: string`

        - `service_account_id: string`

        - `user_agent: string`

      - `ScimDirectorySyncActor object`

        - `type: optional "scim_directory_sync_actor"`

          default: scim_directory_sync_actor

        - `directory_id: string`

        - `workos_event_id: string`

        - `idp_connection_type: optional string or null`

      - `FederatedIdentityActor object`

        A federated external workload authenticated via a verified OIDC token.

        Carries the verified issuer, subject, and audience claims from the
        presented JWT.

        - `type: optional "federated_identity_actor"`

          default: federated_identity_actor

        - `issuer: string`

        - `subject: string`

        - `audience: optional array of string`

        - `ip_address: optional string or null`

        - `user_agent: optional string or null`

      - `FederatedActor object`

        An external identity asserted by a trusted provider — a cloud-provider
        gateway or a customer-registered federation issuer — acting without an
        Anthropic-provisioned account or service account.

        - `type: optional "federated_actor"`

          default: federated_actor

        - `provider: Aws or Azure or Gcp or Oidc`

          - `Aws object`

            Asserting party: the AWS account the organization is bound to.

            - `type: optional "aws"`

              default: aws

            - `account_id: string`

            - `signed_principal: string`

              The AWS-signed ARN of the IAM principal that requested the token.

          - `Azure object`

            Asserting party: the Azure subscription the organization is bound to.

            - `type: optional "azure"`

              default: azure

            - `subscription_id: string`

          - `Gcp object`

            Asserting party: the GCP project the organization is bound to.

            - `type: optional "gcp"`

              default: gcp

            - `project_number: string`

          - `Oidc object`

            Asserting party: a customer-registered OIDC federation issuer.

            - `type: optional "oidc"`

              default: oidc

            - `issuer: optional string or null`

              The federation issuer's URL. Null when the presented credential failed verification.

        - `ip_address: optional string or null`

        - `subject: optional string or null`

          The provider's verified identifier for the caller; its form depends on the provider.

        - `user_agent: optional string or null`

      - `AttestedDeviceActor object`

        An attested mobile device authenticated via Apple App Attest.

        - `type: optional "attested_device_actor"`

          default: attested_device_actor

        - `external_client_id: string`

        - `kid_hash: string`

        - `ip_address: optional string or null`

        - `user_agent: optional string or null`

    - `service_account_id: string`

      Tagged ID of the service account

    - `workspace_id: string`

      Tagged ID of the workspace

    - `id: optional string`

      Unique identifier for the activity e.g. 'activity_abcd1234'

    - `created_at: optional string`

      When this activity occurred.

      format: date-time

    - `organization_id: optional string or null`

      Organization ID this activity is associated with

    - `organization_uuid: optional string or null`

      Organization UUID where the activity occurred. Null when the activity is not tied to an organization (for example, login and logout events or calls to the Compliance API).

    - `updates: optional array of object`

      The field-level changes applied in this update

      - `type: "unspecified" or "workspace_role"`

        The service account's workspace membership field that changed

        - `"unspecified"`

        - `"workspace_role"`

      - `current_value: string`

        Field value immediately after this change

      - `previous_value: string`

        Field value immediately before this change

  - `PlatformSigningKeyCreated object`

    Activity logged when a new request-signing key is registered for the org.

    - `type: optional "platform_signing_key_created"`

      default: platform_signing_key_created

    - `actor: APIActor or UserActor or UnauthenticatedUserActor or 9 more`

      - `APIActor object`

        - `type: optional "api_actor"`

          default: api_actor

        - `api_key_id: string`

        - `ip_address: string`

        - `user_agent: string`

      - `UserActor object`

        - `type: optional "user_actor"`

          default: user_actor

        - `email_address: string`

          format: email

        - `ip_address: string`

        - `user_agent: string`

        - `user_id: string`

      - `UnauthenticatedUserActor object`

        - `type: optional "unauthenticated_user_actor"`

          default: unauthenticated_user_actor

        - `ip_address: string`

        - `user_agent: string`

        - `unauthenticated_email_address: optional string or null`

          format: email

      - `AnthropicActor object`

        - `type: optional "anthropic_actor"`

          default: anthropic_actor

        - `email_address: optional string or null`

          format: email

      - `SystemActor object`

        Automated background processing performed by Anthropic systems, acting
        without a user or customer credential.

        - `type: optional "system_actor"`

          default: system_actor

        - `service: optional string or null`

          Name of the automated process that performed the action, when known.

      - `AgentActor object`

        An agent acting under its own identity rather than a user's.

        - `type: optional "agent_actor"`

          default: agent_actor

        - `agent_id: string`

          The agent's ID, such as "cagt_01HX...".

      - `AdminAPIKeyActor object`

        - `type: optional "admin_api_key_actor"`

          default: admin_api_key_actor

        - `admin_api_key_id: string`

        - `ip_address: string`

        - `user_agent: string`

      - `ServiceAccountActor object`

        - `type: optional "service_account_actor"`

          default: service_account_actor

        - `ip_address: string`

        - `service_account_id: string`

        - `user_agent: string`

      - `ScimDirectorySyncActor object`

        - `type: optional "scim_directory_sync_actor"`

          default: scim_directory_sync_actor

        - `directory_id: string`

        - `workos_event_id: string`

        - `idp_connection_type: optional string or null`

      - `FederatedIdentityActor object`

        A federated external workload authenticated via a verified OIDC token.

        Carries the verified issuer, subject, and audience claims from the
        presented JWT.

        - `type: optional "federated_identity_actor"`

          default: federated_identity_actor

        - `issuer: string`

        - `subject: string`

        - `audience: optional array of string`

        - `ip_address: optional string or null`

        - `user_agent: optional string or null`

      - `FederatedActor object`

        An external identity asserted by a trusted provider — a cloud-provider
        gateway or a customer-registered federation issuer — acting without an
        Anthropic-provisioned account or service account.

        - `type: optional "federated_actor"`

          default: federated_actor

        - `provider: Aws or Azure or Gcp or Oidc`

          - `Aws object`

            Asserting party: the AWS account the organization is bound to.

            - `type: optional "aws"`

              default: aws

            - `account_id: string`

            - `signed_principal: string`

              The AWS-signed ARN of the IAM principal that requested the token.

          - `Azure object`

            Asserting party: the Azure subscription the organization is bound to.

            - `type: optional "azure"`

              default: azure

            - `subscription_id: string`

          - `Gcp object`

            Asserting party: the GCP project the organization is bound to.

            - `type: optional "gcp"`

              default: gcp

            - `project_number: string`

          - `Oidc object`

            Asserting party: a customer-registered OIDC federation issuer.

            - `type: optional "oidc"`

              default: oidc

            - `issuer: optional string or null`

              The federation issuer's URL. Null when the presented credential failed verification.

        - `ip_address: optional string or null`

        - `subject: optional string or null`

          The provider's verified identifier for the caller; its form depends on the provider.

        - `user_agent: optional string or null`

      - `AttestedDeviceActor object`

        An attested mobile device authenticated via Apple App Attest.

        - `type: optional "attested_device_actor"`

          default: attested_device_actor

        - `external_client_id: string`

        - `kid_hash: string`

        - `ip_address: optional string or null`

        - `user_agent: optional string or null`

    - `algorithm: string`

      The signing algorithm (e.g. ecdsa-p256-sha256)

    - `key_backing_type: string`

      The backing type of the key (IN_MEMORY or CLOUD_KMS)

    - `signing_key_id: string`

      The tagged ID of the created signing key

    - `status: string`

      The initial status of the key (ACTIVE or PENDING)

    - `id: optional string`

      Unique identifier for the activity e.g. 'activity_abcd1234'

    - `created_at: optional string`

      When this activity occurred.

      format: date-time

    - `organization_id: optional string or null`

      Organization ID this activity is associated with

    - `organization_uuid: optional string or null`

      Organization UUID where the activity occurred. Null when the activity is not tied to an organization (for example, login and logout events or calls to the Compliance API).

  - `PlatformSigningKeyDeleted object`

    Activity logged when a signing key is permanently deleted.

    - `type: optional "platform_signing_key_deleted"`

      default: platform_signing_key_deleted

    - `actor: APIActor or UserActor or UnauthenticatedUserActor or 9 more`

      - `APIActor object`

        - `type: optional "api_actor"`

          default: api_actor

        - `api_key_id: string`

        - `ip_address: string`

        - `user_agent: string`

      - `UserActor object`

        - `type: optional "user_actor"`

          default: user_actor

        - `email_address: string`

          format: email

        - `ip_address: string`

        - `user_agent: string`

        - `user_id: string`

      - `UnauthenticatedUserActor object`

        - `type: optional "unauthenticated_user_actor"`

          default: unauthenticated_user_actor

        - `ip_address: string`

        - `user_agent: string`

        - `unauthenticated_email_address: optional string or null`

          format: email

      - `AnthropicActor object`

        - `type: optional "anthropic_actor"`

          default: anthropic_actor

        - `email_address: optional string or null`

          format: email

      - `SystemActor object`

        Automated background processing performed by Anthropic systems, acting
        without a user or customer credential.

        - `type: optional "system_actor"`

          default: system_actor

        - `service: optional string or null`

          Name of the automated process that performed the action, when known.

      - `AgentActor object`

        An agent acting under its own identity rather than a user's.

        - `type: optional "agent_actor"`

          default: agent_actor

        - `agent_id: string`

          The agent's ID, such as "cagt_01HX...".

      - `AdminAPIKeyActor object`

        - `type: optional "admin_api_key_actor"`

          default: admin_api_key_actor

        - `admin_api_key_id: string`

        - `ip_address: string`

        - `user_agent: string`

      - `ServiceAccountActor object`

        - `type: optional "service_account_actor"`

          default: service_account_actor

        - `ip_address: string`

        - `service_account_id: string`

        - `user_agent: string`

      - `ScimDirectorySyncActor object`

        - `type: optional "scim_directory_sync_actor"`

          default: scim_directory_sync_actor

        - `directory_id: string`

        - `workos_event_id: string`

        - `idp_connection_type: optional string or null`

      - `FederatedIdentityActor object`

        A federated external workload authenticated via a verified OIDC token.

        Carries the verified issuer, subject, and audience claims from the
        presented JWT.

        - `type: optional "federated_identity_actor"`

          default: federated_identity_actor

        - `issuer: string`

        - `subject: string`

        - `audience: optional array of string`

        - `ip_address: optional string or null`

        - `user_agent: optional string or null`

      - `FederatedActor object`

        An external identity asserted by a trusted provider — a cloud-provider
        gateway or a customer-registered federation issuer — acting without an
        Anthropic-provisioned account or service account.

        - `type: optional "federated_actor"`

          default: federated_actor

        - `provider: Aws or Azure or Gcp or Oidc`

          - `Aws object`

            Asserting party: the AWS account the organization is bound to.

            - `type: optional "aws"`

              default: aws

            - `account_id: string`

            - `signed_principal: string`

              The AWS-signed ARN of the IAM principal that requested the token.

          - `Azure object`

            Asserting party: the Azure subscription the organization is bound to.

            - `type: optional "azure"`

              default: azure

            - `subscription_id: string`

          - `Gcp object`

            Asserting party: the GCP project the organization is bound to.

            - `type: optional "gcp"`

              default: gcp

            - `project_number: string`

          - `Oidc object`

            Asserting party: a customer-registered OIDC federation issuer.

            - `type: optional "oidc"`

              default: oidc

            - `issuer: optional string or null`

              The federation issuer's URL. Null when the presented credential failed verification.

        - `ip_address: optional string or null`

        - `subject: optional string or null`

          The provider's verified identifier for the caller; its form depends on the provider.

        - `user_agent: optional string or null`

      - `AttestedDeviceActor object`

        An attested mobile device authenticated via Apple App Attest.

        - `type: optional "attested_device_actor"`

          default: attested_device_actor

        - `external_client_id: string`

        - `kid_hash: string`

        - `ip_address: optional string or null`

        - `user_agent: optional string or null`

    - `algorithm: string`

      The algorithm of the deleted key

    - `key_backing_type: string`

      The backing type of the deleted key (IN_MEMORY or CLOUD_KMS)

    - `key_name: string`

      The name of the deleted key

    - `signing_key_id: string`

      The tagged ID of the deleted signing key

    - `id: optional string`

      Unique identifier for the activity e.g. 'activity_abcd1234'

    - `created_at: optional string`

      When this activity occurred.

      format: date-time

    - `organization_id: optional string or null`

      Organization ID this activity is associated with

    - `organization_uuid: optional string or null`

      Organization UUID where the activity occurred. Null when the activity is not tied to an organization (for example, login and logout events or calls to the Compliance API).

  - `PlatformSigningKeyRotated object`

    Activity logged when an in-memory signing key is rotated.

    - `type: optional "platform_signing_key_rotated"`

      default: platform_signing_key_rotated

    - `actor: APIActor or UserActor or UnauthenticatedUserActor or 9 more`

      - `APIActor object`

        - `type: optional "api_actor"`

          default: api_actor

        - `api_key_id: string`

        - `ip_address: string`

        - `user_agent: string`

      - `UserActor object`

        - `type: optional "user_actor"`

          default: user_actor

        - `email_address: string`

          format: email

        - `ip_address: string`

        - `user_agent: string`

        - `user_id: string`

      - `UnauthenticatedUserActor object`

        - `type: optional "unauthenticated_user_actor"`

          default: unauthenticated_user_actor

        - `ip_address: string`

        - `user_agent: string`

        - `unauthenticated_email_address: optional string or null`

          format: email

      - `AnthropicActor object`

        - `type: optional "anthropic_actor"`

          default: anthropic_actor

        - `email_address: optional string or null`

          format: email

      - `SystemActor object`

        Automated background processing performed by Anthropic systems, acting
        without a user or customer credential.

        - `type: optional "system_actor"`

          default: system_actor

        - `service: optional string or null`

          Name of the automated process that performed the action, when known.

      - `AgentActor object`

        An agent acting under its own identity rather than a user's.

        - `type: optional "agent_actor"`

          default: agent_actor

        - `agent_id: string`

          The agent's ID, such as "cagt_01HX...".

      - `AdminAPIKeyActor object`

        - `type: optional "admin_api_key_actor"`

          default: admin_api_key_actor

        - `admin_api_key_id: string`

        - `ip_address: string`

        - `user_agent: string`

      - `ServiceAccountActor object`

        - `type: optional "service_account_actor"`

          default: service_account_actor

        - `ip_address: string`

        - `service_account_id: string`

        - `user_agent: string`

      - `ScimDirectorySyncActor object`

        - `type: optional "scim_directory_sync_actor"`

          default: scim_directory_sync_actor

        - `directory_id: string`

        - `workos_event_id: string`

        - `idp_connection_type: optional string or null`

      - `FederatedIdentityActor object`

        A federated external workload authenticated via a verified OIDC token.

        Carries the verified issuer, subject, and audience claims from the
        presented JWT.

        - `type: optional "federated_identity_actor"`

          default: federated_identity_actor

        - `issuer: string`

        - `subject: string`

        - `audience: optional array of string`

        - `ip_address: optional string or null`

        - `user_agent: optional string or null`

      - `FederatedActor object`

        An external identity asserted by a trusted provider — a cloud-provider
        gateway or a customer-registered federation issuer — acting without an
        Anthropic-provisioned account or service account.

        - `type: optional "federated_actor"`

          default: federated_actor

        - `provider: Aws or Azure or Gcp or Oidc`

          - `Aws object`

            Asserting party: the AWS account the organization is bound to.

            - `type: optional "aws"`

              default: aws

            - `account_id: string`

            - `signed_principal: string`

              The AWS-signed ARN of the IAM principal that requested the token.

          - `Azure object`

            Asserting party: the Azure subscription the organization is bound to.

            - `type: optional "azure"`

              default: azure

            - `subscription_id: string`

          - `Gcp object`

            Asserting party: the GCP project the organization is bound to.

            - `type: optional "gcp"`

              default: gcp

            - `project_number: string`

          - `Oidc object`

            Asserting party: a customer-registered OIDC federation issuer.

            - `type: optional "oidc"`

              default: oidc

            - `issuer: optional string or null`

              The federation issuer's URL. Null when the presented credential failed verification.

        - `ip_address: optional string or null`

        - `subject: optional string or null`

          The provider's verified identifier for the caller; its form depends on the provider.

        - `user_agent: optional string or null`

      - `AttestedDeviceActor object`

        An attested mobile device authenticated via Apple App Attest.

        - `type: optional "attested_device_actor"`

          default: attested_device_actor

        - `external_client_id: string`

        - `kid_hash: string`

        - `ip_address: optional string or null`

        - `user_agent: optional string or null`

    - `algorithm: string`

      The algorithm of the new key

    - `key_group_identifier: string`

      The key group identifier linking old and new keys

    - `new_signing_key_id: string`

      The tagged ID of the newly created key

    - `old_signing_key_id: string`

      The tagged ID of the expired old key

    - `id: optional string`

      Unique identifier for the activity e.g. 'activity_abcd1234'

    - `created_at: optional string`

      When this activity occurred.

      format: date-time

    - `organization_id: optional string or null`

      Organization ID this activity is associated with

    - `organization_uuid: optional string or null`

      Organization UUID where the activity occurred. Null when the activity is not tied to an organization (for example, login and logout events or calls to the Compliance API).

  - `PlatformSkillVersionContentDownloaded object`

    The content of a skill version was downloaded through the Skills API.

    - `type: optional "platform_skill_version_content_downloaded"`

      default: platform_skill_version_content_downloaded

    - `actor: APIActor or UserActor or UnauthenticatedUserActor or 9 more`

      - `APIActor object`

        - `type: optional "api_actor"`

          default: api_actor

        - `api_key_id: string`

        - `ip_address: string`

        - `user_agent: string`

      - `UserActor object`

        - `type: optional "user_actor"`

          default: user_actor

        - `email_address: string`

          format: email

        - `ip_address: string`

        - `user_agent: string`

        - `user_id: string`

      - `UnauthenticatedUserActor object`

        - `type: optional "unauthenticated_user_actor"`

          default: unauthenticated_user_actor

        - `ip_address: string`

        - `user_agent: string`

        - `unauthenticated_email_address: optional string or null`

          format: email

      - `AnthropicActor object`

        - `type: optional "anthropic_actor"`

          default: anthropic_actor

        - `email_address: optional string or null`

          format: email

      - `SystemActor object`

        Automated background processing performed by Anthropic systems, acting
        without a user or customer credential.

        - `type: optional "system_actor"`

          default: system_actor

        - `service: optional string or null`

          Name of the automated process that performed the action, when known.

      - `AgentActor object`

        An agent acting under its own identity rather than a user's.

        - `type: optional "agent_actor"`

          default: agent_actor

        - `agent_id: string`

          The agent's ID, such as "cagt_01HX...".

      - `AdminAPIKeyActor object`

        - `type: optional "admin_api_key_actor"`

          default: admin_api_key_actor

        - `admin_api_key_id: string`

        - `ip_address: string`

        - `user_agent: string`

      - `ServiceAccountActor object`

        - `type: optional "service_account_actor"`

          default: service_account_actor

        - `ip_address: string`

        - `service_account_id: string`

        - `user_agent: string`

      - `ScimDirectorySyncActor object`

        - `type: optional "scim_directory_sync_actor"`

          default: scim_directory_sync_actor

        - `directory_id: string`

        - `workos_event_id: string`

        - `idp_connection_type: optional string or null`

      - `FederatedIdentityActor object`

        A federated external workload authenticated via a verified OIDC token.

        Carries the verified issuer, subject, and audience claims from the
        presented JWT.

        - `type: optional "federated_identity_actor"`

          default: federated_identity_actor

        - `issuer: string`

        - `subject: string`

        - `audience: optional array of string`

        - `ip_address: optional string or null`

        - `user_agent: optional string or null`

      - `FederatedActor object`

        An external identity asserted by a trusted provider — a cloud-provider
        gateway or a customer-registered federation issuer — acting without an
        Anthropic-provisioned account or service account.

        - `type: optional "federated_actor"`

          default: federated_actor

        - `provider: Aws or Azure or Gcp or Oidc`

          - `Aws object`

            Asserting party: the AWS account the organization is bound to.

            - `type: optional "aws"`

              default: aws

            - `account_id: string`

            - `signed_principal: string`

              The AWS-signed ARN of the IAM principal that requested the token.

          - `Azure object`

            Asserting party: the Azure subscription the organization is bound to.

            - `type: optional "azure"`

              default: azure

            - `subscription_id: string`

          - `Gcp object`

            Asserting party: the GCP project the organization is bound to.

            - `type: optional "gcp"`

              default: gcp

            - `project_number: string`

          - `Oidc object`

            Asserting party: a customer-registered OIDC federation issuer.

            - `type: optional "oidc"`

              default: oidc

            - `issuer: optional string or null`

              The federation issuer's URL. Null when the presented credential failed verification.

        - `ip_address: optional string or null`

        - `subject: optional string or null`

          The provider's verified identifier for the caller; its form depends on the provider.

        - `user_agent: optional string or null`

      - `AttestedDeviceActor object`

        An attested mobile device authenticated via Apple App Attest.

        - `type: optional "attested_device_actor"`

          default: attested_device_actor

        - `external_client_id: string`

        - `kid_hash: string`

        - `ip_address: optional string or null`

        - `user_agent: optional string or null`

    - `skill_id: string`

      The tagged ID of the skill

    - `version: string`

      The version of the skill whose content was downloaded

    - `id: optional string`

      Unique identifier for the activity e.g. 'activity_abcd1234'

    - `created_at: optional string`

      When this activity occurred.

      format: date-time

    - `organization_id: optional string or null`

      Organization ID this activity is associated with

    - `organization_uuid: optional string or null`

      Organization UUID where the activity occurred. Null when the activity is not tied to an organization (for example, login and logout events or calls to the Compliance API).

  - `PlatformSkillVersionCreated object`

    Activity logged when a skill version is created via POST /v1/skills/{skill_id}/versions.

    - `type: optional "platform_skill_version_created"`

      default: platform_skill_version_created

    - `actor: APIActor or UserActor or UnauthenticatedUserActor or 9 more`

      - `APIActor object`

        - `type: optional "api_actor"`

          default: api_actor

        - `api_key_id: string`

        - `ip_address: string`

        - `user_agent: string`

      - `UserActor object`

        - `type: optional "user_actor"`

          default: user_actor

        - `email_address: string`

          format: email

        - `ip_address: string`

        - `user_agent: string`

        - `user_id: string`

      - `UnauthenticatedUserActor object`

        - `type: optional "unauthenticated_user_actor"`

          default: unauthenticated_user_actor

        - `ip_address: string`

        - `user_agent: string`

        - `unauthenticated_email_address: optional string or null`

          format: email

      - `AnthropicActor object`

        - `type: optional "anthropic_actor"`

          default: anthropic_actor

        - `email_address: optional string or null`

          format: email

      - `SystemActor object`

        Automated background processing performed by Anthropic systems, acting
        without a user or customer credential.

        - `type: optional "system_actor"`

          default: system_actor

        - `service: optional string or null`

          Name of the automated process that performed the action, when known.

      - `AgentActor object`

        An agent acting under its own identity rather than a user's.

        - `type: optional "agent_actor"`

          default: agent_actor

        - `agent_id: string`

          The agent's ID, such as "cagt_01HX...".

      - `AdminAPIKeyActor object`

        - `type: optional "admin_api_key_actor"`

          default: admin_api_key_actor

        - `admin_api_key_id: string`

        - `ip_address: string`

        - `user_agent: string`

      - `ServiceAccountActor object`

        - `type: optional "service_account_actor"`

          default: service_account_actor

        - `ip_address: string`

        - `service_account_id: string`

        - `user_agent: string`

      - `ScimDirectorySyncActor object`

        - `type: optional "scim_directory_sync_actor"`

          default: scim_directory_sync_actor

        - `directory_id: string`

        - `workos_event_id: string`

        - `idp_connection_type: optional string or null`

      - `FederatedIdentityActor object`

        A federated external workload authenticated via a verified OIDC token.

        Carries the verified issuer, subject, and audience claims from the
        presented JWT.

        - `type: optional "federated_identity_actor"`

          default: federated_identity_actor

        - `issuer: string`

        - `subject: string`

        - `audience: optional array of string`

        - `ip_address: optional string or null`

        - `user_agent: optional string or null`

      - `FederatedActor object`

        An external identity asserted by a trusted provider — a cloud-provider
        gateway or a customer-registered federation issuer — acting without an
        Anthropic-provisioned account or service account.

        - `type: optional "federated_actor"`

          default: federated_actor

        - `provider: Aws or Azure or Gcp or Oidc`

          - `Aws object`

            Asserting party: the AWS account the organization is bound to.

            - `type: optional "aws"`

              default: aws

            - `account_id: string`

            - `signed_principal: string`

              The AWS-signed ARN of the IAM principal that requested the token.

          - `Azure object`

            Asserting party: the Azure subscription the organization is bound to.

            - `type: optional "azure"`

              default: azure

            - `subscription_id: string`

          - `Gcp object`

            Asserting party: the GCP project the organization is bound to.

            - `type: optional "gcp"`

              default: gcp

            - `project_number: string`

          - `Oidc object`

            Asserting party: a customer-registered OIDC federation issuer.

            - `type: optional "oidc"`

              default: oidc

            - `issuer: optional string or null`

              The federation issuer's URL. Null when the presented credential failed verification.

        - `ip_address: optional string or null`

        - `subject: optional string or null`

          The provider's verified identifier for the caller; its form depends on the provider.

        - `user_agent: optional string or null`

      - `AttestedDeviceActor object`

        An attested mobile device authenticated via Apple App Attest.

        - `type: optional "attested_device_actor"`

          default: attested_device_actor

        - `external_client_id: string`

        - `kid_hash: string`

        - `ip_address: optional string or null`

        - `user_agent: optional string or null`

    - `skill_id: string`

      The tagged ID of the skill

    - `version: string`

      The version number of the created version

    - `id: optional string`

      Unique identifier for the activity e.g. 'activity_abcd1234'

    - `created_at: optional string`

      When this activity occurred.

      format: date-time

    - `organization_id: optional string or null`

      Organization ID this activity is associated with

    - `organization_uuid: optional string or null`

      Organization UUID where the activity occurred. Null when the activity is not tied to an organization (for example, login and logout events or calls to the Compliance API).

  - `PlatformSkillVersionDeleted object`

    Activity logged when a skill version is deleted via DELETE /v1/skills/{skill_id}/versions/{version}.

    - `type: optional "platform_skill_version_deleted"`

      default: platform_skill_version_deleted

    - `actor: APIActor or UserActor or UnauthenticatedUserActor or 9 more`

      - `APIActor object`

        - `type: optional "api_actor"`

          default: api_actor

        - `api_key_id: string`

        - `ip_address: string`

        - `user_agent: string`

      - `UserActor object`

        - `type: optional "user_actor"`

          default: user_actor

        - `email_address: string`

          format: email

        - `ip_address: string`

        - `user_agent: string`

        - `user_id: string`

      - `UnauthenticatedUserActor object`

        - `type: optional "unauthenticated_user_actor"`

          default: unauthenticated_user_actor

        - `ip_address: string`

        - `user_agent: string`

        - `unauthenticated_email_address: optional string or null`

          format: email

      - `AnthropicActor object`

        - `type: optional "anthropic_actor"`

          default: anthropic_actor

        - `email_address: optional string or null`

          format: email

      - `SystemActor object`

        Automated background processing performed by Anthropic systems, acting
        without a user or customer credential.

        - `type: optional "system_actor"`

          default: system_actor

        - `service: optional string or null`

          Name of the automated process that performed the action, when known.

      - `AgentActor object`

        An agent acting under its own identity rather than a user's.

        - `type: optional "agent_actor"`

          default: agent_actor

        - `agent_id: string`

          The agent's ID, such as "cagt_01HX...".

      - `AdminAPIKeyActor object`

        - `type: optional "admin_api_key_actor"`

          default: admin_api_key_actor

        - `admin_api_key_id: string`

        - `ip_address: string`

        - `user_agent: string`

      - `ServiceAccountActor object`

        - `type: optional "service_account_actor"`

          default: service_account_actor

        - `ip_address: string`

        - `service_account_id: string`

        - `user_agent: string`

      - `ScimDirectorySyncActor object`

        - `type: optional "scim_directory_sync_actor"`

          default: scim_directory_sync_actor

        - `directory_id: string`

        - `workos_event_id: string`

        - `idp_connection_type: optional string or null`

      - `FederatedIdentityActor object`

        A federated external workload authenticated via a verified OIDC token.

        Carries the verified issuer, subject, and audience claims from the
        presented JWT.

        - `type: optional "federated_identity_actor"`

          default: federated_identity_actor

        - `issuer: string`

        - `subject: string`

        - `audience: optional array of string`

        - `ip_address: optional string or null`

        - `user_agent: optional string or null`

      - `FederatedActor object`

        An external identity asserted by a trusted provider — a cloud-provider
        gateway or a customer-registered federation issuer — acting without an
        Anthropic-provisioned account or service account.

        - `type: optional "federated_actor"`

          default: federated_actor

        - `provider: Aws or Azure or Gcp or Oidc`

          - `Aws object`

            Asserting party: the AWS account the organization is bound to.

            - `type: optional "aws"`

              default: aws

            - `account_id: string`

            - `signed_principal: string`

              The AWS-signed ARN of the IAM principal that requested the token.

          - `Azure object`

            Asserting party: the Azure subscription the organization is bound to.

            - `type: optional "azure"`

              default: azure

            - `subscription_id: string`

          - `Gcp object`

            Asserting party: the GCP project the organization is bound to.

            - `type: optional "gcp"`

              default: gcp

            - `project_number: string`

          - `Oidc object`

            Asserting party: a customer-registered OIDC federation issuer.

            - `type: optional "oidc"`

              default: oidc

            - `issuer: optional string or null`

              The federation issuer's URL. Null when the presented credential failed verification.

        - `ip_address: optional string or null`

        - `subject: optional string or null`

          The provider's verified identifier for the caller; its form depends on the provider.

        - `user_agent: optional string or null`

      - `AttestedDeviceActor object`

        An attested mobile device authenticated via Apple App Attest.

        - `type: optional "attested_device_actor"`

          default: attested_device_actor

        - `external_client_id: string`

        - `kid_hash: string`

        - `ip_address: optional string or null`

        - `user_agent: optional string or null`

    - `skill_id: string`

      The tagged ID of the skill

    - `version: string`

      The version number of the deleted version

    - `id: optional string`

      Unique identifier for the activity e.g. 'activity_abcd1234'

    - `created_at: optional string`

      When this activity occurred.

      format: date-time

    - `organization_id: optional string or null`

      Organization ID this activity is associated with

    - `organization_uuid: optional string or null`

      Organization UUID where the activity occurred. Null when the activity is not tied to an organization (for example, login and logout events or calls to the Compliance API).

  - `PlatformSpendLimitAlertEmailsUpdated object`

    Spend limit alert email addresses and role targets were updated for an org.

    - `type: optional "platform_spend_limit_alert_emails_updated"`

      default: platform_spend_limit_alert_emails_updated

    - `actor: APIActor or UserActor or UnauthenticatedUserActor or 9 more`

      - `APIActor object`

        - `type: optional "api_actor"`

          default: api_actor

        - `api_key_id: string`

        - `ip_address: string`

        - `user_agent: string`

      - `UserActor object`

        - `type: optional "user_actor"`

          default: user_actor

        - `email_address: string`

          format: email

        - `ip_address: string`

        - `user_agent: string`

        - `user_id: string`

      - `UnauthenticatedUserActor object`

        - `type: optional "unauthenticated_user_actor"`

          default: unauthenticated_user_actor

        - `ip_address: string`

        - `user_agent: string`

        - `unauthenticated_email_address: optional string or null`

          format: email

      - `AnthropicActor object`

        - `type: optional "anthropic_actor"`

          default: anthropic_actor

        - `email_address: optional string or null`

          format: email

      - `SystemActor object`

        Automated background processing performed by Anthropic systems, acting
        without a user or customer credential.

        - `type: optional "system_actor"`

          default: system_actor

        - `service: optional string or null`

          Name of the automated process that performed the action, when known.

      - `AgentActor object`

        An agent acting under its own identity rather than a user's.

        - `type: optional "agent_actor"`

          default: agent_actor

        - `agent_id: string`

          The agent's ID, such as "cagt_01HX...".

      - `AdminAPIKeyActor object`

        - `type: optional "admin_api_key_actor"`

          default: admin_api_key_actor

        - `admin_api_key_id: string`

        - `ip_address: string`

        - `user_agent: string`

      - `ServiceAccountActor object`

        - `type: optional "service_account_actor"`

          default: service_account_actor

        - `ip_address: string`

        - `service_account_id: string`

        - `user_agent: string`

      - `ScimDirectorySyncActor object`

        - `type: optional "scim_directory_sync_actor"`

          default: scim_directory_sync_actor

        - `directory_id: string`

        - `workos_event_id: string`

        - `idp_connection_type: optional string or null`

      - `FederatedIdentityActor object`

        A federated external workload authenticated via a verified OIDC token.

        Carries the verified issuer, subject, and audience claims from the
        presented JWT.

        - `type: optional "federated_identity_actor"`

          default: federated_identity_actor

        - `issuer: string`

        - `subject: string`

        - `audience: optional array of string`

        - `ip_address: optional string or null`

        - `user_agent: optional string or null`

      - `FederatedActor object`

        An external identity asserted by a trusted provider — a cloud-provider
        gateway or a customer-registered federation issuer — acting without an
        Anthropic-provisioned account or service account.

        - `type: optional "federated_actor"`

          default: federated_actor

        - `provider: Aws or Azure or Gcp or Oidc`

          - `Aws object`

            Asserting party: the AWS account the organization is bound to.

            - `type: optional "aws"`

              default: aws

            - `account_id: string`

            - `signed_principal: string`

              The AWS-signed ARN of the IAM principal that requested the token.

          - `Azure object`

            Asserting party: the Azure subscription the organization is bound to.

            - `type: optional "azure"`

              default: azure

            - `subscription_id: string`

          - `Gcp object`

            Asserting party: the GCP project the organization is bound to.

            - `type: optional "gcp"`

              default: gcp

            - `project_number: string`

          - `Oidc object`

            Asserting party: a customer-registered OIDC federation issuer.

            - `type: optional "oidc"`

              default: oidc

            - `issuer: optional string or null`

              The federation issuer's URL. Null when the presented credential failed verification.

        - `ip_address: optional string or null`

        - `subject: optional string or null`

          The provider's verified identifier for the caller; its form depends on the provider.

        - `user_agent: optional string or null`

      - `AttestedDeviceActor object`

        An attested mobile device authenticated via Apple App Attest.

        - `type: optional "attested_device_actor"`

          default: attested_device_actor

        - `external_client_id: string`

        - `kid_hash: string`

        - `ip_address: optional string or null`

        - `user_agent: optional string or null`

    - `id: optional string`

      Unique identifier for the activity e.g. 'activity_abcd1234'

    - `alert_emails: optional array of string or null`

      Updated list of alert email addresses.

    - `alerted_roles: optional array of string or null`

      Updated list of alerted roles.

    - `created_at: optional string`

      When this activity occurred.

      format: date-time

    - `organization_id: optional string or null`

      Organization ID this activity is associated with

    - `organization_uuid: optional string or null`

      Organization UUID where the activity occurred. Null when the activity is not tied to an organization (for example, login and logout events or calls to the Compliance API).

  - `PlatformSpendLimitCreated object`

    An org-level fixed-dollar spend limit was created.

    - `type: optional "platform_spend_limit_created"`

      default: platform_spend_limit_created

    - `actor: APIActor or UserActor or UnauthenticatedUserActor or 9 more`

      - `APIActor object`

        - `type: optional "api_actor"`

          default: api_actor

        - `api_key_id: string`

        - `ip_address: string`

        - `user_agent: string`

      - `UserActor object`

        - `type: optional "user_actor"`

          default: user_actor

        - `email_address: string`

          format: email

        - `ip_address: string`

        - `user_agent: string`

        - `user_id: string`

      - `UnauthenticatedUserActor object`

        - `type: optional "unauthenticated_user_actor"`

          default: unauthenticated_user_actor

        - `ip_address: string`

        - `user_agent: string`

        - `unauthenticated_email_address: optional string or null`

          format: email

      - `AnthropicActor object`

        - `type: optional "anthropic_actor"`

          default: anthropic_actor

        - `email_address: optional string or null`

          format: email

      - `SystemActor object`

        Automated background processing performed by Anthropic systems, acting
        without a user or customer credential.

        - `type: optional "system_actor"`

          default: system_actor

        - `service: optional string or null`

          Name of the automated process that performed the action, when known.

      - `AgentActor object`

        An agent acting under its own identity rather than a user's.

        - `type: optional "agent_actor"`

          default: agent_actor

        - `agent_id: string`

          The agent's ID, such as "cagt_01HX...".

      - `AdminAPIKeyActor object`

        - `type: optional "admin_api_key_actor"`

          default: admin_api_key_actor

        - `admin_api_key_id: string`

        - `ip_address: string`

        - `user_agent: string`

      - `ServiceAccountActor object`

        - `type: optional "service_account_actor"`

          default: service_account_actor

        - `ip_address: string`

        - `service_account_id: string`

        - `user_agent: string`

      - `ScimDirectorySyncActor object`

        - `type: optional "scim_directory_sync_actor"`

          default: scim_directory_sync_actor

        - `directory_id: string`

        - `workos_event_id: string`

        - `idp_connection_type: optional string or null`

      - `FederatedIdentityActor object`

        A federated external workload authenticated via a verified OIDC token.

        Carries the verified issuer, subject, and audience claims from the
        presented JWT.

        - `type: optional "federated_identity_actor"`

          default: federated_identity_actor

        - `issuer: string`

        - `subject: string`

        - `audience: optional array of string`

        - `ip_address: optional string or null`

        - `user_agent: optional string or null`

      - `FederatedActor object`

        An external identity asserted by a trusted provider — a cloud-provider
        gateway or a customer-registered federation issuer — acting without an
        Anthropic-provisioned account or service account.

        - `type: optional "federated_actor"`

          default: federated_actor

        - `provider: Aws or Azure or Gcp or Oidc`

          - `Aws object`

            Asserting party: the AWS account the organization is bound to.

            - `type: optional "aws"`

              default: aws

            - `account_id: string`

            - `signed_principal: string`

              The AWS-signed ARN of the IAM principal that requested the token.

          - `Azure object`

            Asserting party: the Azure subscription the organization is bound to.

            - `type: optional "azure"`

              default: azure

            - `subscription_id: string`

          - `Gcp object`

            Asserting party: the GCP project the organization is bound to.

            - `type: optional "gcp"`

              default: gcp

            - `project_number: string`

          - `Oidc object`

            Asserting party: a customer-registered OIDC federation issuer.

            - `type: optional "oidc"`

              default: oidc

            - `issuer: optional string or null`

              The federation issuer's URL. Null when the presented credential failed verification.

        - `ip_address: optional string or null`

        - `subject: optional string or null`

          The provider's verified identifier for the caller; its form depends on the provider.

        - `user_agent: optional string or null`

      - `AttestedDeviceActor object`

        An attested mobile device authenticated via Apple App Attest.

        - `type: optional "attested_device_actor"`

          default: attested_device_actor

        - `external_client_id: string`

        - `kid_hash: string`

        - `ip_address: optional string or null`

        - `user_agent: optional string or null`

    - `id: optional string`

      Unique identifier for the activity e.g. 'activity_abcd1234'

    - `created_at: optional string`

      When this activity occurred.

      format: date-time

    - `limit_action: optional string or null`

      The action taken when the limit is reached (notify_only or notify_and_pause).

    - `limit_usd: optional number or null`

      The spend limit threshold in USD cents.

    - `organization_id: optional string or null`

      Organization ID this activity is associated with

    - `organization_uuid: optional string or null`

      Organization UUID where the activity occurred. Null when the activity is not tied to an organization (for example, login and logout events or calls to the Compliance API).

    - `request_source: optional "admin_api" or "console" or "unspecified" or null`

      Where the change was made: "console" (in the Claude Console) or "admin_api" (through the Admin API).

      - `"admin_api"`

      - `"console"`

      - `"unspecified"`

    - `tagged_spend_limit_id: optional string or null`

      Tagged ID of the spend limit (for example "spl_01..."), as the Admin API returns it.

  - `PlatformSpendLimitDeleted object`

    An org-level spend limit was removed.

    - `type: optional "platform_spend_limit_deleted"`

      default: platform_spend_limit_deleted

    - `actor: APIActor or UserActor or UnauthenticatedUserActor or 9 more`

      - `APIActor object`

        - `type: optional "api_actor"`

          default: api_actor

        - `api_key_id: string`

        - `ip_address: string`

        - `user_agent: string`

      - `UserActor object`

        - `type: optional "user_actor"`

          default: user_actor

        - `email_address: string`

          format: email

        - `ip_address: string`

        - `user_agent: string`

        - `user_id: string`

      - `UnauthenticatedUserActor object`

        - `type: optional "unauthenticated_user_actor"`

          default: unauthenticated_user_actor

        - `ip_address: string`

        - `user_agent: string`

        - `unauthenticated_email_address: optional string or null`

          format: email

      - `AnthropicActor object`

        - `type: optional "anthropic_actor"`

          default: anthropic_actor

        - `email_address: optional string or null`

          format: email

      - `SystemActor object`

        Automated background processing performed by Anthropic systems, acting
        without a user or customer credential.

        - `type: optional "system_actor"`

          default: system_actor

        - `service: optional string or null`

          Name of the automated process that performed the action, when known.

      - `AgentActor object`

        An agent acting under its own identity rather than a user's.

        - `type: optional "agent_actor"`

          default: agent_actor

        - `agent_id: string`

          The agent's ID, such as "cagt_01HX...".

      - `AdminAPIKeyActor object`

        - `type: optional "admin_api_key_actor"`

          default: admin_api_key_actor

        - `admin_api_key_id: string`

        - `ip_address: string`

        - `user_agent: string`

      - `ServiceAccountActor object`

        - `type: optional "service_account_actor"`

          default: service_account_actor

        - `ip_address: string`

        - `service_account_id: string`

        - `user_agent: string`

      - `ScimDirectorySyncActor object`

        - `type: optional "scim_directory_sync_actor"`

          default: scim_directory_sync_actor

        - `directory_id: string`

        - `workos_event_id: string`

        - `idp_connection_type: optional string or null`

      - `FederatedIdentityActor object`

        A federated external workload authenticated via a verified OIDC token.

        Carries the verified issuer, subject, and audience claims from the
        presented JWT.

        - `type: optional "federated_identity_actor"`

          default: federated_identity_actor

        - `issuer: string`

        - `subject: string`

        - `audience: optional array of string`

        - `ip_address: optional string or null`

        - `user_agent: optional string or null`

      - `FederatedActor object`

        An external identity asserted by a trusted provider — a cloud-provider
        gateway or a customer-registered federation issuer — acting without an
        Anthropic-provisioned account or service account.

        - `type: optional "federated_actor"`

          default: federated_actor

        - `provider: Aws or Azure or Gcp or Oidc`

          - `Aws object`

            Asserting party: the AWS account the organization is bound to.

            - `type: optional "aws"`

              default: aws

            - `account_id: string`

            - `signed_principal: string`

              The AWS-signed ARN of the IAM principal that requested the token.

          - `Azure object`

            Asserting party: the Azure subscription the organization is bound to.

            - `type: optional "azure"`

              default: azure

            - `subscription_id: string`

          - `Gcp object`

            Asserting party: the GCP project the organization is bound to.

            - `type: optional "gcp"`

              default: gcp

            - `project_number: string`

          - `Oidc object`

            Asserting party: a customer-registered OIDC federation issuer.

            - `type: optional "oidc"`

              default: oidc

            - `issuer: optional string or null`

              The federation issuer's URL. Null when the presented credential failed verification.

        - `ip_address: optional string or null`

        - `subject: optional string or null`

          The provider's verified identifier for the caller; its form depends on the provider.

        - `user_agent: optional string or null`

      - `AttestedDeviceActor object`

        An attested mobile device authenticated via Apple App Attest.

        - `type: optional "attested_device_actor"`

          default: attested_device_actor

        - `external_client_id: string`

        - `kid_hash: string`

        - `ip_address: optional string or null`

        - `user_agent: optional string or null`

    - `id: optional string`

      Unique identifier for the activity e.g. 'activity_abcd1234'

    - `created_at: optional string`

      When this activity occurred.

      format: date-time

    - `organization_id: optional string or null`

      Organization ID this activity is associated with

    - `organization_uuid: optional string or null`

      Organization UUID where the activity occurred. Null when the activity is not tied to an organization (for example, login and logout events or calls to the Compliance API).

    - `request_source: optional "admin_api" or "console" or "unspecified" or null`

      Where the change was made: "console" (in the Claude Console) or "admin_api" (through the Admin API).

      - `"admin_api"`

      - `"console"`

      - `"unspecified"`

    - `spend_limit_id: optional string or null`

      UUID of the deleted spend limit.

    - `tagged_spend_limit_id: optional string or null`

      Tagged ID of the spend limit (for example "spl_01..."), as the Admin API returns it.

  - `PlatformSpendLimitUpdated object`

    The amount of an org-level spend limit was changed, or the limit was snoozed or its snooze was removed.

    - `type: optional "platform_spend_limit_updated"`

      default: platform_spend_limit_updated

    - `actor: APIActor or UserActor or UnauthenticatedUserActor or 9 more`

      - `APIActor object`

        - `type: optional "api_actor"`

          default: api_actor

        - `api_key_id: string`

        - `ip_address: string`

        - `user_agent: string`

      - `UserActor object`

        - `type: optional "user_actor"`

          default: user_actor

        - `email_address: string`

          format: email

        - `ip_address: string`

        - `user_agent: string`

        - `user_id: string`

      - `UnauthenticatedUserActor object`

        - `type: optional "unauthenticated_user_actor"`

          default: unauthenticated_user_actor

        - `ip_address: string`

        - `user_agent: string`

        - `unauthenticated_email_address: optional string or null`

          format: email

      - `AnthropicActor object`

        - `type: optional "anthropic_actor"`

          default: anthropic_actor

        - `email_address: optional string or null`

          format: email

      - `SystemActor object`

        Automated background processing performed by Anthropic systems, acting
        without a user or customer credential.

        - `type: optional "system_actor"`

          default: system_actor

        - `service: optional string or null`

          Name of the automated process that performed the action, when known.

      - `AgentActor object`

        An agent acting under its own identity rather than a user's.

        - `type: optional "agent_actor"`

          default: agent_actor

        - `agent_id: string`

          The agent's ID, such as "cagt_01HX...".

      - `AdminAPIKeyActor object`

        - `type: optional "admin_api_key_actor"`

          default: admin_api_key_actor

        - `admin_api_key_id: string`

        - `ip_address: string`

        - `user_agent: string`

      - `ServiceAccountActor object`

        - `type: optional "service_account_actor"`

          default: service_account_actor

        - `ip_address: string`

        - `service_account_id: string`

        - `user_agent: string`

      - `ScimDirectorySyncActor object`

        - `type: optional "scim_directory_sync_actor"`

          default: scim_directory_sync_actor

        - `directory_id: string`

        - `workos_event_id: string`

        - `idp_connection_type: optional string or null`

      - `FederatedIdentityActor object`

        A federated external workload authenticated via a verified OIDC token.

        Carries the verified issuer, subject, and audience claims from the
        presented JWT.

        - `type: optional "federated_identity_actor"`

          default: federated_identity_actor

        - `issuer: string`

        - `subject: string`

        - `audience: optional array of string`

        - `ip_address: optional string or null`

        - `user_agent: optional string or null`

      - `FederatedActor object`

        An external identity asserted by a trusted provider — a cloud-provider
        gateway or a customer-registered federation issuer — acting without an
        Anthropic-provisioned account or service account.

        - `type: optional "federated_actor"`

          default: federated_actor

        - `provider: Aws or Azure or Gcp or Oidc`

          - `Aws object`

            Asserting party: the AWS account the organization is bound to.

            - `type: optional "aws"`

              default: aws

            - `account_id: string`

            - `signed_principal: string`

              The AWS-signed ARN of the IAM principal that requested the token.

          - `Azure object`

            Asserting party: the Azure subscription the organization is bound to.

            - `type: optional "azure"`

              default: azure

            - `subscription_id: string`

          - `Gcp object`

            Asserting party: the GCP project the organization is bound to.

            - `type: optional "gcp"`

              default: gcp

            - `project_number: string`

          - `Oidc object`

            Asserting party: a customer-registered OIDC federation issuer.

            - `type: optional "oidc"`

              default: oidc

            - `issuer: optional string or null`

              The federation issuer's URL. Null when the presented credential failed verification.

        - `ip_address: optional string or null`

        - `subject: optional string or null`

          The provider's verified identifier for the caller; its form depends on the provider.

        - `user_agent: optional string or null`

      - `AttestedDeviceActor object`

        An attested mobile device authenticated via Apple App Attest.

        - `type: optional "attested_device_actor"`

          default: attested_device_actor

        - `external_client_id: string`

        - `kid_hash: string`

        - `ip_address: optional string or null`

        - `user_agent: optional string or null`

    - `id: optional string`

      Unique identifier for the activity e.g. 'activity_abcd1234'

    - `created_at: optional string`

      When this activity occurred.

      format: date-time

    - `ignore: optional boolean or null`

      Whether the limit is being snoozed (ignored). Unset when the amount changed.

    - `limit_action: optional string or null`

      The action taken when the limit is reached (notify_only or notify_and_pause). Set only when the amount changed.

    - `limit_usd: optional number or null`

      The spend limit threshold in USD cents after the change. Set only when the amount changed.

    - `organization_id: optional string or null`

      Organization ID this activity is associated with

    - `organization_uuid: optional string or null`

      Organization UUID where the activity occurred. Null when the activity is not tied to an organization (for example, login and logout events or calls to the Compliance API).

    - `previous_limit_usd: optional number or null`

      The spend limit threshold in USD cents before the change. Set only when the amount changed.

    - `request_source: optional "admin_api" or "console" or "unspecified" or null`

      Where the change was made: "console" (in the Claude Console) or "admin_api" (through the Admin API).

      - `"admin_api"`

      - `"console"`

      - `"unspecified"`

    - `spend_limit_id: optional string or null`

      UUID of the spend limit.

    - `tagged_spend_limit_id: optional string or null`

      Tagged ID of the spend limit (for example "spl_01..."), as the Admin API returns it.

  - `PlatformTelemetryDestinationAutoDisabled object`

    A telemetry destination was disabled automatically after deliveries to it failed, so no telemetry is sent to it until an administrator enables it again.

    - `type: optional "platform_telemetry_destination_auto_disabled"`

      default: platform_telemetry_destination_auto_disabled

    - `actor: APIActor or UserActor or UnauthenticatedUserActor or 9 more`

      - `APIActor object`

        - `type: optional "api_actor"`

          default: api_actor

        - `api_key_id: string`

        - `ip_address: string`

        - `user_agent: string`

      - `UserActor object`

        - `type: optional "user_actor"`

          default: user_actor

        - `email_address: string`

          format: email

        - `ip_address: string`

        - `user_agent: string`

        - `user_id: string`

      - `UnauthenticatedUserActor object`

        - `type: optional "unauthenticated_user_actor"`

          default: unauthenticated_user_actor

        - `ip_address: string`

        - `user_agent: string`

        - `unauthenticated_email_address: optional string or null`

          format: email

      - `AnthropicActor object`

        - `type: optional "anthropic_actor"`

          default: anthropic_actor

        - `email_address: optional string or null`

          format: email

      - `SystemActor object`

        Automated background processing performed by Anthropic systems, acting
        without a user or customer credential.

        - `type: optional "system_actor"`

          default: system_actor

        - `service: optional string or null`

          Name of the automated process that performed the action, when known.

      - `AgentActor object`

        An agent acting under its own identity rather than a user's.

        - `type: optional "agent_actor"`

          default: agent_actor

        - `agent_id: string`

          The agent's ID, such as "cagt_01HX...".

      - `AdminAPIKeyActor object`

        - `type: optional "admin_api_key_actor"`

          default: admin_api_key_actor

        - `admin_api_key_id: string`

        - `ip_address: string`

        - `user_agent: string`

      - `ServiceAccountActor object`

        - `type: optional "service_account_actor"`

          default: service_account_actor

        - `ip_address: string`

        - `service_account_id: string`

        - `user_agent: string`

      - `ScimDirectorySyncActor object`

        - `type: optional "scim_directory_sync_actor"`

          default: scim_directory_sync_actor

        - `directory_id: string`

        - `workos_event_id: string`

        - `idp_connection_type: optional string or null`

      - `FederatedIdentityActor object`

        A federated external workload authenticated via a verified OIDC token.

        Carries the verified issuer, subject, and audience claims from the
        presented JWT.

        - `type: optional "federated_identity_actor"`

          default: federated_identity_actor

        - `issuer: string`

        - `subject: string`

        - `audience: optional array of string`

        - `ip_address: optional string or null`

        - `user_agent: optional string or null`

      - `FederatedActor object`

        An external identity asserted by a trusted provider — a cloud-provider
        gateway or a customer-registered federation issuer — acting without an
        Anthropic-provisioned account or service account.

        - `type: optional "federated_actor"`

          default: federated_actor

        - `provider: Aws or Azure or Gcp or Oidc`

          - `Aws object`

            Asserting party: the AWS account the organization is bound to.

            - `type: optional "aws"`

              default: aws

            - `account_id: string`

            - `signed_principal: string`

              The AWS-signed ARN of the IAM principal that requested the token.

          - `Azure object`

            Asserting party: the Azure subscription the organization is bound to.

            - `type: optional "azure"`

              default: azure

            - `subscription_id: string`

          - `Gcp object`

            Asserting party: the GCP project the organization is bound to.

            - `type: optional "gcp"`

              default: gcp

            - `project_number: string`

          - `Oidc object`

            Asserting party: a customer-registered OIDC federation issuer.

            - `type: optional "oidc"`

              default: oidc

            - `issuer: optional string or null`

              The federation issuer's URL. Null when the presented credential failed verification.

        - `ip_address: optional string or null`

        - `subject: optional string or null`

          The provider's verified identifier for the caller; its form depends on the provider.

        - `user_agent: optional string or null`

      - `AttestedDeviceActor object`

        An attested mobile device authenticated via Apple App Attest.

        - `type: optional "attested_device_actor"`

          default: attested_device_actor

        - `external_client_id: string`

        - `kid_hash: string`

        - `ip_address: optional string or null`

        - `user_agent: optional string or null`

    - `telemetry_destination_id: string`

      Tagged telemetry destination ID, e.g. "tdst_01HX...".

    - `trigger: "invalid_address" or "redirect" or "sustained_failure" or "unspecified"`

      Why the destination was disabled: deliveries failed for longer than Anthropic allows ("sustained_failure"), they failed that long and the hostname does not resolve to a public address ("invalid_address"), or the endpoint answered with an HTTP redirect ("redirect").

      - `"invalid_address"`

      - `"redirect"`

      - `"sustained_failure"`

      - `"unspecified"`

    - `id: optional string`

      Unique identifier for the activity e.g. 'activity_abcd1234'

    - `created_at: optional string`

      When this activity occurred.

      format: date-time

    - `organization_id: optional string or null`

      Organization ID this activity is associated with

    - `organization_uuid: optional string or null`

      Organization UUID where the activity occurred. Null when the activity is not tied to an organization (for example, login and logout events or calls to the Compliance API).

  - `PlatformTelemetryDestinationCreated object`

    A telemetry destination was registered for the organization.

    - `type: optional "platform_telemetry_destination_created"`

      default: platform_telemetry_destination_created

    - `actor: APIActor or UserActor or UnauthenticatedUserActor or 9 more`

      - `APIActor object`

        - `type: optional "api_actor"`

          default: api_actor

        - `api_key_id: string`

        - `ip_address: string`

        - `user_agent: string`

      - `UserActor object`

        - `type: optional "user_actor"`

          default: user_actor

        - `email_address: string`

          format: email

        - `ip_address: string`

        - `user_agent: string`

        - `user_id: string`

      - `UnauthenticatedUserActor object`

        - `type: optional "unauthenticated_user_actor"`

          default: unauthenticated_user_actor

        - `ip_address: string`

        - `user_agent: string`

        - `unauthenticated_email_address: optional string or null`

          format: email

      - `AnthropicActor object`

        - `type: optional "anthropic_actor"`

          default: anthropic_actor

        - `email_address: optional string or null`

          format: email

      - `SystemActor object`

        Automated background processing performed by Anthropic systems, acting
        without a user or customer credential.

        - `type: optional "system_actor"`

          default: system_actor

        - `service: optional string or null`

          Name of the automated process that performed the action, when known.

      - `AgentActor object`

        An agent acting under its own identity rather than a user's.

        - `type: optional "agent_actor"`

          default: agent_actor

        - `agent_id: string`

          The agent's ID, such as "cagt_01HX...".

      - `AdminAPIKeyActor object`

        - `type: optional "admin_api_key_actor"`

          default: admin_api_key_actor

        - `admin_api_key_id: string`

        - `ip_address: string`

        - `user_agent: string`

      - `ServiceAccountActor object`

        - `type: optional "service_account_actor"`

          default: service_account_actor

        - `ip_address: string`

        - `service_account_id: string`

        - `user_agent: string`

      - `ScimDirectorySyncActor object`

        - `type: optional "scim_directory_sync_actor"`

          default: scim_directory_sync_actor

        - `directory_id: string`

        - `workos_event_id: string`

        - `idp_connection_type: optional string or null`

      - `FederatedIdentityActor object`

        A federated external workload authenticated via a verified OIDC token.

        Carries the verified issuer, subject, and audience claims from the
        presented JWT.

        - `type: optional "federated_identity_actor"`

          default: federated_identity_actor

        - `issuer: string`

        - `subject: string`

        - `audience: optional array of string`

        - `ip_address: optional string or null`

        - `user_agent: optional string or null`

      - `FederatedActor object`

        An external identity asserted by a trusted provider — a cloud-provider
        gateway or a customer-registered federation issuer — acting without an
        Anthropic-provisioned account or service account.

        - `type: optional "federated_actor"`

          default: federated_actor

        - `provider: Aws or Azure or Gcp or Oidc`

          - `Aws object`

            Asserting party: the AWS account the organization is bound to.

            - `type: optional "aws"`

              default: aws

            - `account_id: string`

            - `signed_principal: string`

              The AWS-signed ARN of the IAM principal that requested the token.

          - `Azure object`

            Asserting party: the Azure subscription the organization is bound to.

            - `type: optional "azure"`

              default: azure

            - `subscription_id: string`

          - `Gcp object`

            Asserting party: the GCP project the organization is bound to.

            - `type: optional "gcp"`

              default: gcp

            - `project_number: string`

          - `Oidc object`

            Asserting party: a customer-registered OIDC federation issuer.

            - `type: optional "oidc"`

              default: oidc

            - `issuer: optional string or null`

              The federation issuer's URL. Null when the presented credential failed verification.

        - `ip_address: optional string or null`

        - `subject: optional string or null`

          The provider's verified identifier for the caller; its form depends on the provider.

        - `user_agent: optional string or null`

      - `AttestedDeviceActor object`

        An attested mobile device authenticated via Apple App Attest.

        - `type: optional "attested_device_actor"`

          default: attested_device_actor

        - `external_client_id: string`

        - `kid_hash: string`

        - `ip_address: optional string or null`

        - `user_agent: optional string or null`

    - `telemetry_destination_id: string`

      Tagged telemetry destination ID, e.g. "tdst_01HX...".

    - `id: optional string`

      Unique identifier for the activity e.g. 'activity_abcd1234'

    - `created_at: optional string`

      When this activity occurred.

      format: date-time

    - `endpoint_url: optional string or null`

      The scheme, host and port of the destination's endpoint URL, e.g. "https://collector.example.com", with no path. Older events can carry the whole URL as stored.

    - `organization_id: optional string or null`

      Organization ID this activity is associated with

    - `organization_uuid: optional string or null`

      Organization UUID where the activity occurred. Null when the activity is not tied to an organization (for example, login and logout events or calls to the Compliance API).

    - `traces: optional object or null`

      The destination's settings for traces.

      - `content_mode: string`

        What the exported spans contain: "metadata_only", or "content" when they also carry message and tool content.

      - `enabled: boolean`

        Whether the destination receives traces.

      - `endpoint_url: optional string or null`

        The scheme, host and port of the destination's separate traces URL, e.g. "https://collector.example.com", with no path. Older events can carry the whole URL as stored. Omitted when the destination has none; traces then go to the whole endpoint URL plus "/v1/traces".

      - `max_content_bytes: optional number or null`

        The most bytes of content that one exported span keeps; omitted when the destination sets no bound and only Anthropic's maximum applies.

    - `workspaces: optional object or null`

      Which workspaces the destination covers, as the API returns it: its type only, "all", "include" or "exclude". The workspaces put on its list by the same request are recorded as workspace_added activities.

      - `type: string`

        "all": every workspace of the organization; "include": the workspaces on the destination's list; "exclude": every workspace but those on its list.

  - `PlatformTelemetryDestinationDeleted object`

    A telemetry destination was deleted.

    - `type: optional "platform_telemetry_destination_deleted"`

      default: platform_telemetry_destination_deleted

    - `actor: APIActor or UserActor or UnauthenticatedUserActor or 9 more`

      - `APIActor object`

        - `type: optional "api_actor"`

          default: api_actor

        - `api_key_id: string`

        - `ip_address: string`

        - `user_agent: string`

      - `UserActor object`

        - `type: optional "user_actor"`

          default: user_actor

        - `email_address: string`

          format: email

        - `ip_address: string`

        - `user_agent: string`

        - `user_id: string`

      - `UnauthenticatedUserActor object`

        - `type: optional "unauthenticated_user_actor"`

          default: unauthenticated_user_actor

        - `ip_address: string`

        - `user_agent: string`

        - `unauthenticated_email_address: optional string or null`

          format: email

      - `AnthropicActor object`

        - `type: optional "anthropic_actor"`

          default: anthropic_actor

        - `email_address: optional string or null`

          format: email

      - `SystemActor object`

        Automated background processing performed by Anthropic systems, acting
        without a user or customer credential.

        - `type: optional "system_actor"`

          default: system_actor

        - `service: optional string or null`

          Name of the automated process that performed the action, when known.

      - `AgentActor object`

        An agent acting under its own identity rather than a user's.

        - `type: optional "agent_actor"`

          default: agent_actor

        - `agent_id: string`

          The agent's ID, such as "cagt_01HX...".

      - `AdminAPIKeyActor object`

        - `type: optional "admin_api_key_actor"`

          default: admin_api_key_actor

        - `admin_api_key_id: string`

        - `ip_address: string`

        - `user_agent: string`

      - `ServiceAccountActor object`

        - `type: optional "service_account_actor"`

          default: service_account_actor

        - `ip_address: string`

        - `service_account_id: string`

        - `user_agent: string`

      - `ScimDirectorySyncActor object`

        - `type: optional "scim_directory_sync_actor"`

          default: scim_directory_sync_actor

        - `directory_id: string`

        - `workos_event_id: string`

        - `idp_connection_type: optional string or null`

      - `FederatedIdentityActor object`

        A federated external workload authenticated via a verified OIDC token.

        Carries the verified issuer, subject, and audience claims from the
        presented JWT.

        - `type: optional "federated_identity_actor"`

          default: federated_identity_actor

        - `issuer: string`

        - `subject: string`

        - `audience: optional array of string`

        - `ip_address: optional string or null`

        - `user_agent: optional string or null`

      - `FederatedActor object`

        An external identity asserted by a trusted provider — a cloud-provider
        gateway or a customer-registered federation issuer — acting without an
        Anthropic-provisioned account or service account.

        - `type: optional "federated_actor"`

          default: federated_actor

        - `provider: Aws or Azure or Gcp or Oidc`

          - `Aws object`

            Asserting party: the AWS account the organization is bound to.

            - `type: optional "aws"`

              default: aws

            - `account_id: string`

            - `signed_principal: string`

              The AWS-signed ARN of the IAM principal that requested the token.

          - `Azure object`

            Asserting party: the Azure subscription the organization is bound to.

            - `type: optional "azure"`

              default: azure

            - `subscription_id: string`

          - `Gcp object`

            Asserting party: the GCP project the organization is bound to.

            - `type: optional "gcp"`

              default: gcp

            - `project_number: string`

          - `Oidc object`

            Asserting party: a customer-registered OIDC federation issuer.

            - `type: optional "oidc"`

              default: oidc

            - `issuer: optional string or null`

              The federation issuer's URL. Null when the presented credential failed verification.

        - `ip_address: optional string or null`

        - `subject: optional string or null`

          The provider's verified identifier for the caller; its form depends on the provider.

        - `user_agent: optional string or null`

      - `AttestedDeviceActor object`

        An attested mobile device authenticated via Apple App Attest.

        - `type: optional "attested_device_actor"`

          default: attested_device_actor

        - `external_client_id: string`

        - `kid_hash: string`

        - `ip_address: optional string or null`

        - `user_agent: optional string or null`

    - `telemetry_destination_id: string`

      Tagged telemetry destination ID, e.g. "tdst_01HX...".

    - `id: optional string`

      Unique identifier for the activity e.g. 'activity_abcd1234'

    - `created_at: optional string`

      When this activity occurred.

      format: date-time

    - `organization_id: optional string or null`

      Organization ID this activity is associated with

    - `organization_uuid: optional string or null`

      Organization UUID where the activity occurred. Null when the activity is not tied to an organization (for example, login and logout events or calls to the Compliance API).

  - `PlatformTelemetryDestinationUpdated object`

    A telemetry destination's configuration was updated. State changes and changes of its workspace scope (the type, or the list through an update's workspace_ids) are included; the workspaces an update took off or put on the list are also recorded as workspace_removed and workspace_added activities. Previous and current values are recorded only for the endpoint URL, the traces URL, the content mode and the workspaces type.

    - `type: optional "platform_telemetry_destination_updated"`

      default: platform_telemetry_destination_updated

    - `actor: APIActor or UserActor or UnauthenticatedUserActor or 9 more`

      - `APIActor object`

        - `type: optional "api_actor"`

          default: api_actor

        - `api_key_id: string`

        - `ip_address: string`

        - `user_agent: string`

      - `UserActor object`

        - `type: optional "user_actor"`

          default: user_actor

        - `email_address: string`

          format: email

        - `ip_address: string`

        - `user_agent: string`

        - `user_id: string`

      - `UnauthenticatedUserActor object`

        - `type: optional "unauthenticated_user_actor"`

          default: unauthenticated_user_actor

        - `ip_address: string`

        - `user_agent: string`

        - `unauthenticated_email_address: optional string or null`

          format: email

      - `AnthropicActor object`

        - `type: optional "anthropic_actor"`

          default: anthropic_actor

        - `email_address: optional string or null`

          format: email

      - `SystemActor object`

        Automated background processing performed by Anthropic systems, acting
        without a user or customer credential.

        - `type: optional "system_actor"`

          default: system_actor

        - `service: optional string or null`

          Name of the automated process that performed the action, when known.

      - `AgentActor object`

        An agent acting under its own identity rather than a user's.

        - `type: optional "agent_actor"`

          default: agent_actor

        - `agent_id: string`

          The agent's ID, such as "cagt_01HX...".

      - `AdminAPIKeyActor object`

        - `type: optional "admin_api_key_actor"`

          default: admin_api_key_actor

        - `admin_api_key_id: string`

        - `ip_address: string`

        - `user_agent: string`

      - `ServiceAccountActor object`

        - `type: optional "service_account_actor"`

          default: service_account_actor

        - `ip_address: string`

        - `service_account_id: string`

        - `user_agent: string`

      - `ScimDirectorySyncActor object`

        - `type: optional "scim_directory_sync_actor"`

          default: scim_directory_sync_actor

        - `directory_id: string`

        - `workos_event_id: string`

        - `idp_connection_type: optional string or null`

      - `FederatedIdentityActor object`

        A federated external workload authenticated via a verified OIDC token.

        Carries the verified issuer, subject, and audience claims from the
        presented JWT.

        - `type: optional "federated_identity_actor"`

          default: federated_identity_actor

        - `issuer: string`

        - `subject: string`

        - `audience: optional array of string`

        - `ip_address: optional string or null`

        - `user_agent: optional string or null`

      - `FederatedActor object`

        An external identity asserted by a trusted provider — a cloud-provider
        gateway or a customer-registered federation issuer — acting without an
        Anthropic-provisioned account or service account.

        - `type: optional "federated_actor"`

          default: federated_actor

        - `provider: Aws or Azure or Gcp or Oidc`

          - `Aws object`

            Asserting party: the AWS account the organization is bound to.

            - `type: optional "aws"`

              default: aws

            - `account_id: string`

            - `signed_principal: string`

              The AWS-signed ARN of the IAM principal that requested the token.

          - `Azure object`

            Asserting party: the Azure subscription the organization is bound to.

            - `type: optional "azure"`

              default: azure

            - `subscription_id: string`

          - `Gcp object`

            Asserting party: the GCP project the organization is bound to.

            - `type: optional "gcp"`

              default: gcp

            - `project_number: string`

          - `Oidc object`

            Asserting party: a customer-registered OIDC federation issuer.

            - `type: optional "oidc"`

              default: oidc

            - `issuer: optional string or null`

              The federation issuer's URL. Null when the presented credential failed verification.

        - `ip_address: optional string or null`

        - `subject: optional string or null`

          The provider's verified identifier for the caller; its form depends on the provider.

        - `user_agent: optional string or null`

      - `AttestedDeviceActor object`

        An attested mobile device authenticated via Apple App Attest.

        - `type: optional "attested_device_actor"`

          default: attested_device_actor

        - `external_client_id: string`

        - `kid_hash: string`

        - `ip_address: optional string or null`

        - `user_agent: optional string or null`

    - `telemetry_destination_id: string`

      Tagged telemetry destination ID, e.g. "tdst_01HX...".

    - `id: optional string`

      Unique identifier for the activity e.g. 'activity_abcd1234'

    - `created_at: optional string`

      When this activity occurred.

      format: date-time

    - `organization_id: optional string or null`

      Organization ID this activity is associated with

    - `organization_uuid: optional string or null`

      Organization UUID where the activity occurred. Null when the activity is not tied to an organization (for example, login and logout events or calls to the Compliance API).

    - `updated_fields: optional array of string`

      Names of the configuration fields whose value changed, e.g. "endpoint_url", "headers", "state"; "traces" when any setting for traces changed. Header names and values are never included.

    - `updates: optional array of object`

      The field-level value changes in this update, in this order: an "endpoint_url" entry when the endpoint URL changed, a "traces_endpoint_url" entry when the traces URL changed, a "traces_content_mode" entry when the content mode changed, and a "workspaces" entry ("all", "include" or "exclude") when the workspaces type changed; empty otherwise.

      - `type: "endpoint_url" or "traces_content_mode" or "traces_endpoint_url" or 2 more`

        The destination field that changed

        - `"endpoint_url"`

        - `"traces_content_mode"`

        - `"traces_endpoint_url"`

        - `"unspecified"`

        - `"workspaces"`

      - `current_value: string`

        Field value immediately after this change

      - `previous_value: string`

        Field value immediately before this change

  - `PlatformTelemetryDestinationWorkspaceAdded object`

    A workspace was added to the workspace list of a telemetry destination. When the list type is "include", the destination starts to receive the spans of that workspace; when it is "exclude", the destination stops receiving them.

    - `type: optional "platform_telemetry_destination_workspace_added"`

      default: platform_telemetry_destination_workspace_added

    - `actor: APIActor or UserActor or UnauthenticatedUserActor or 9 more`

      - `APIActor object`

        - `type: optional "api_actor"`

          default: api_actor

        - `api_key_id: string`

        - `ip_address: string`

        - `user_agent: string`

      - `UserActor object`

        - `type: optional "user_actor"`

          default: user_actor

        - `email_address: string`

          format: email

        - `ip_address: string`

        - `user_agent: string`

        - `user_id: string`

      - `UnauthenticatedUserActor object`

        - `type: optional "unauthenticated_user_actor"`

          default: unauthenticated_user_actor

        - `ip_address: string`

        - `user_agent: string`

        - `unauthenticated_email_address: optional string or null`

          format: email

      - `AnthropicActor object`

        - `type: optional "anthropic_actor"`

          default: anthropic_actor

        - `email_address: optional string or null`

          format: email

      - `SystemActor object`

        Automated background processing performed by Anthropic systems, acting
        without a user or customer credential.

        - `type: optional "system_actor"`

          default: system_actor

        - `service: optional string or null`

          Name of the automated process that performed the action, when known.

      - `AgentActor object`

        An agent acting under its own identity rather than a user's.

        - `type: optional "agent_actor"`

          default: agent_actor

        - `agent_id: string`

          The agent's ID, such as "cagt_01HX...".

      - `AdminAPIKeyActor object`

        - `type: optional "admin_api_key_actor"`

          default: admin_api_key_actor

        - `admin_api_key_id: string`

        - `ip_address: string`

        - `user_agent: string`

      - `ServiceAccountActor object`

        - `type: optional "service_account_actor"`

          default: service_account_actor

        - `ip_address: string`

        - `service_account_id: string`

        - `user_agent: string`

      - `ScimDirectorySyncActor object`

        - `type: optional "scim_directory_sync_actor"`

          default: scim_directory_sync_actor

        - `directory_id: string`

        - `workos_event_id: string`

        - `idp_connection_type: optional string or null`

      - `FederatedIdentityActor object`

        A federated external workload authenticated via a verified OIDC token.

        Carries the verified issuer, subject, and audience claims from the
        presented JWT.

        - `type: optional "federated_identity_actor"`

          default: federated_identity_actor

        - `issuer: string`

        - `subject: string`

        - `audience: optional array of string`

        - `ip_address: optional string or null`

        - `user_agent: optional string or null`

      - `FederatedActor object`

        An external identity asserted by a trusted provider — a cloud-provider
        gateway or a customer-registered federation issuer — acting without an
        Anthropic-provisioned account or service account.

        - `type: optional "federated_actor"`

          default: federated_actor

        - `provider: Aws or Azure or Gcp or Oidc`

          - `Aws object`

            Asserting party: the AWS account the organization is bound to.

            - `type: optional "aws"`

              default: aws

            - `account_id: string`

            - `signed_principal: string`

              The AWS-signed ARN of the IAM principal that requested the token.

          - `Azure object`

            Asserting party: the Azure subscription the organization is bound to.

            - `type: optional "azure"`

              default: azure

            - `subscription_id: string`

          - `Gcp object`

            Asserting party: the GCP project the organization is bound to.

            - `type: optional "gcp"`

              default: gcp

            - `project_number: string`

          - `Oidc object`

            Asserting party: a customer-registered OIDC federation issuer.

            - `type: optional "oidc"`

              default: oidc

            - `issuer: optional string or null`

              The federation issuer's URL. Null when the presented credential failed verification.

        - `ip_address: optional string or null`

        - `subject: optional string or null`

          The provider's verified identifier for the caller; its form depends on the provider.

        - `user_agent: optional string or null`

      - `AttestedDeviceActor object`

        An attested mobile device authenticated via Apple App Attest.

        - `type: optional "attested_device_actor"`

          default: attested_device_actor

        - `external_client_id: string`

        - `kid_hash: string`

        - `ip_address: optional string or null`

        - `user_agent: optional string or null`

    - `telemetry_destination_id: string`

      Tagged telemetry destination ID, e.g. "tdst_01HX...".

    - `workspace_id: string`

      Tagged ID of the workspace put on the list, e.g. "wrkspc_01HX...".

    - `id: optional string`

      Unique identifier for the activity e.g. 'activity_abcd1234'

    - `created_at: optional string`

      When this activity occurred.

      format: date-time

    - `organization_id: optional string or null`

      Organization ID this activity is associated with

    - `organization_uuid: optional string or null`

      Organization UUID where the activity occurred. Null when the activity is not tied to an organization (for example, login and logout events or calls to the Compliance API).

  - `PlatformTelemetryDestinationWorkspaceRemoved object`

    A workspace was removed from the workspace list of a telemetry destination, by a change to the list or because the destination was deleted. When the list type is "include", the destination stops receiving the spans of that workspace; when it is "exclude", the destination receives them again unless the destination was deleted.

    - `type: optional "platform_telemetry_destination_workspace_removed"`

      default: platform_telemetry_destination_workspace_removed

    - `actor: APIActor or UserActor or UnauthenticatedUserActor or 9 more`

      - `APIActor object`

        - `type: optional "api_actor"`

          default: api_actor

        - `api_key_id: string`

        - `ip_address: string`

        - `user_agent: string`

      - `UserActor object`

        - `type: optional "user_actor"`

          default: user_actor

        - `email_address: string`

          format: email

        - `ip_address: string`

        - `user_agent: string`

        - `user_id: string`

      - `UnauthenticatedUserActor object`

        - `type: optional "unauthenticated_user_actor"`

          default: unauthenticated_user_actor

        - `ip_address: string`

        - `user_agent: string`

        - `unauthenticated_email_address: optional string or null`

          format: email

      - `AnthropicActor object`

        - `type: optional "anthropic_actor"`

          default: anthropic_actor

        - `email_address: optional string or null`

          format: email

      - `SystemActor object`

        Automated background processing performed by Anthropic systems, acting
        without a user or customer credential.

        - `type: optional "system_actor"`

          default: system_actor

        - `service: optional string or null`

          Name of the automated process that performed the action, when known.

      - `AgentActor object`

        An agent acting under its own identity rather than a user's.

        - `type: optional "agent_actor"`

          default: agent_actor

        - `agent_id: string`

          The agent's ID, such as "cagt_01HX...".

      - `AdminAPIKeyActor object`

        - `type: optional "admin_api_key_actor"`

          default: admin_api_key_actor

        - `admin_api_key_id: string`

        - `ip_address: string`

        - `user_agent: string`

      - `ServiceAccountActor object`

        - `type: optional "service_account_actor"`

          default: service_account_actor

        - `ip_address: string`

        - `service_account_id: string`

        - `user_agent: string`

      - `ScimDirectorySyncActor object`

        - `type: optional "scim_directory_sync_actor"`

          default: scim_directory_sync_actor

        - `directory_id: string`

        - `workos_event_id: string`

        - `idp_connection_type: optional string or null`

      - `FederatedIdentityActor object`

        A federated external workload authenticated via a verified OIDC token.

        Carries the verified issuer, subject, and audience claims from the
        presented JWT.

        - `type: optional "federated_identity_actor"`

          default: federated_identity_actor

        - `issuer: string`

        - `subject: string`

        - `audience: optional array of string`

        - `ip_address: optional string or null`

        - `user_agent: optional string or null`

      - `FederatedActor object`

        An external identity asserted by a trusted provider — a cloud-provider
        gateway or a customer-registered federation issuer — acting without an
        Anthropic-provisioned account or service account.

        - `type: optional "federated_actor"`

          default: federated_actor

        - `provider: Aws or Azure or Gcp or Oidc`

          - `Aws object`

            Asserting party: the AWS account the organization is bound to.

            - `type: optional "aws"`

              default: aws

            - `account_id: string`

            - `signed_principal: string`

              The AWS-signed ARN of the IAM principal that requested the token.

          - `Azure object`

            Asserting party: the Azure subscription the organization is bound to.

            - `type: optional "azure"`

              default: azure

            - `subscription_id: string`

          - `Gcp object`

            Asserting party: the GCP project the organization is bound to.

            - `type: optional "gcp"`

              default: gcp

            - `project_number: string`

          - `Oidc object`

            Asserting party: a customer-registered OIDC federation issuer.

            - `type: optional "oidc"`

              default: oidc

            - `issuer: optional string or null`

              The federation issuer's URL. Null when the presented credential failed verification.

        - `ip_address: optional string or null`

        - `subject: optional string or null`

          The provider's verified identifier for the caller; its form depends on the provider.

        - `user_agent: optional string or null`

      - `AttestedDeviceActor object`

        An attested mobile device authenticated via Apple App Attest.

        - `type: optional "attested_device_actor"`

          default: attested_device_actor

        - `external_client_id: string`

        - `kid_hash: string`

        - `ip_address: optional string or null`

        - `user_agent: optional string or null`

    - `telemetry_destination_id: string`

      Tagged telemetry destination ID, e.g. "tdst_01HX...".

    - `workspace_id: string`

      Tagged ID of the workspace taken off the list, e.g. "wrkspc_01HX...".

    - `id: optional string`

      Unique identifier for the activity e.g. 'activity_abcd1234'

    - `created_at: optional string`

      When this activity occurred.

      format: date-time

    - `organization_id: optional string or null`

      Organization ID this activity is associated with

    - `organization_uuid: optional string or null`

      Organization UUID where the activity occurred. Null when the activity is not tied to an organization (for example, login and logout events or calls to the Compliance API).

  - `PlatformUsageReportClaudeCodeViewed object`

    The Claude Code usage report was viewed.

    - `type: optional "platform_usage_report_claude_code_viewed"`

      default: platform_usage_report_claude_code_viewed

    - `actor: APIActor or UserActor or UnauthenticatedUserActor or 9 more`

      - `APIActor object`

        - `type: optional "api_actor"`

          default: api_actor

        - `api_key_id: string`

        - `ip_address: string`

        - `user_agent: string`

      - `UserActor object`

        - `type: optional "user_actor"`

          default: user_actor

        - `email_address: string`

          format: email

        - `ip_address: string`

        - `user_agent: string`

        - `user_id: string`

      - `UnauthenticatedUserActor object`

        - `type: optional "unauthenticated_user_actor"`

          default: unauthenticated_user_actor

        - `ip_address: string`

        - `user_agent: string`

        - `unauthenticated_email_address: optional string or null`

          format: email

      - `AnthropicActor object`

        - `type: optional "anthropic_actor"`

          default: anthropic_actor

        - `email_address: optional string or null`

          format: email

      - `SystemActor object`

        Automated background processing performed by Anthropic systems, acting
        without a user or customer credential.

        - `type: optional "system_actor"`

          default: system_actor

        - `service: optional string or null`

          Name of the automated process that performed the action, when known.

      - `AgentActor object`

        An agent acting under its own identity rather than a user's.

        - `type: optional "agent_actor"`

          default: agent_actor

        - `agent_id: string`

          The agent's ID, such as "cagt_01HX...".

      - `AdminAPIKeyActor object`

        - `type: optional "admin_api_key_actor"`

          default: admin_api_key_actor

        - `admin_api_key_id: string`

        - `ip_address: string`

        - `user_agent: string`

      - `ServiceAccountActor object`

        - `type: optional "service_account_actor"`

          default: service_account_actor

        - `ip_address: string`

        - `service_account_id: string`

        - `user_agent: string`

      - `ScimDirectorySyncActor object`

        - `type: optional "scim_directory_sync_actor"`

          default: scim_directory_sync_actor

        - `directory_id: string`

        - `workos_event_id: string`

        - `idp_connection_type: optional string or null`

      - `FederatedIdentityActor object`

        A federated external workload authenticated via a verified OIDC token.

        Carries the verified issuer, subject, and audience claims from the
        presented JWT.

        - `type: optional "federated_identity_actor"`

          default: federated_identity_actor

        - `issuer: string`

        - `subject: string`

        - `audience: optional array of string`

        - `ip_address: optional string or null`

        - `user_agent: optional string or null`

      - `FederatedActor object`

        An external identity asserted by a trusted provider — a cloud-provider
        gateway or a customer-registered federation issuer — acting without an
        Anthropic-provisioned account or service account.

        - `type: optional "federated_actor"`

          default: federated_actor

        - `provider: Aws or Azure or Gcp or Oidc`

          - `Aws object`

            Asserting party: the AWS account the organization is bound to.

            - `type: optional "aws"`

              default: aws

            - `account_id: string`

            - `signed_principal: string`

              The AWS-signed ARN of the IAM principal that requested the token.

          - `Azure object`

            Asserting party: the Azure subscription the organization is bound to.

            - `type: optional "azure"`

              default: azure

            - `subscription_id: string`

          - `Gcp object`

            Asserting party: the GCP project the organization is bound to.

            - `type: optional "gcp"`

              default: gcp

            - `project_number: string`

          - `Oidc object`

            Asserting party: a customer-registered OIDC federation issuer.

            - `type: optional "oidc"`

              default: oidc

            - `issuer: optional string or null`

              The federation issuer's URL. Null when the presented credential failed verification.

        - `ip_address: optional string or null`

        - `subject: optional string or null`

          The provider's verified identifier for the caller; its form depends on the provider.

        - `user_agent: optional string or null`

      - `AttestedDeviceActor object`

        An attested mobile device authenticated via Apple App Attest.

        - `type: optional "attested_device_actor"`

          default: attested_device_actor

        - `external_client_id: string`

        - `kid_hash: string`

        - `ip_address: optional string or null`

        - `user_agent: optional string or null`

    - `id: optional string`

      Unique identifier for the activity e.g. 'activity_abcd1234'

    - `created_at: optional string`

      When this activity occurred.

      format: date-time

    - `organization_id: optional string or null`

      Organization ID this activity is associated with

    - `organization_uuid: optional string or null`

      Organization UUID where the activity occurred. Null when the activity is not tied to an organization (for example, login and logout events or calls to the Compliance API).

  - `PlatformUsageReportMessagesViewed object`

    The messages usage report was viewed.

    - `type: optional "platform_usage_report_messages_viewed"`

      default: platform_usage_report_messages_viewed

    - `actor: APIActor or UserActor or UnauthenticatedUserActor or 9 more`

      - `APIActor object`

        - `type: optional "api_actor"`

          default: api_actor

        - `api_key_id: string`

        - `ip_address: string`

        - `user_agent: string`

      - `UserActor object`

        - `type: optional "user_actor"`

          default: user_actor

        - `email_address: string`

          format: email

        - `ip_address: string`

        - `user_agent: string`

        - `user_id: string`

      - `UnauthenticatedUserActor object`

        - `type: optional "unauthenticated_user_actor"`

          default: unauthenticated_user_actor

        - `ip_address: string`

        - `user_agent: string`

        - `unauthenticated_email_address: optional string or null`

          format: email

      - `AnthropicActor object`

        - `type: optional "anthropic_actor"`

          default: anthropic_actor

        - `email_address: optional string or null`

          format: email

      - `SystemActor object`

        Automated background processing performed by Anthropic systems, acting
        without a user or customer credential.

        - `type: optional "system_actor"`

          default: system_actor

        - `service: optional string or null`

          Name of the automated process that performed the action, when known.

      - `AgentActor object`

        An agent acting under its own identity rather than a user's.

        - `type: optional "agent_actor"`

          default: agent_actor

        - `agent_id: string`

          The agent's ID, such as "cagt_01HX...".

      - `AdminAPIKeyActor object`

        - `type: optional "admin_api_key_actor"`

          default: admin_api_key_actor

        - `admin_api_key_id: string`

        - `ip_address: string`

        - `user_agent: string`

      - `ServiceAccountActor object`

        - `type: optional "service_account_actor"`

          default: service_account_actor

        - `ip_address: string`

        - `service_account_id: string`

        - `user_agent: string`

      - `ScimDirectorySyncActor object`

        - `type: optional "scim_directory_sync_actor"`

          default: scim_directory_sync_actor

        - `directory_id: string`

        - `workos_event_id: string`

        - `idp_connection_type: optional string or null`

      - `FederatedIdentityActor object`

        A federated external workload authenticated via a verified OIDC token.

        Carries the verified issuer, subject, and audience claims from the
        presented JWT.

        - `type: optional "federated_identity_actor"`

          default: federated_identity_actor

        - `issuer: string`

        - `subject: string`

        - `audience: optional array of string`

        - `ip_address: optional string or null`

        - `user_agent: optional string or null`

      - `FederatedActor object`

        An external identity asserted by a trusted provider — a cloud-provider
        gateway or a customer-registered federation issuer — acting without an
        Anthropic-provisioned account or service account.

        - `type: optional "federated_actor"`

          default: federated_actor

        - `provider: Aws or Azure or Gcp or Oidc`

          - `Aws object`

            Asserting party: the AWS account the organization is bound to.

            - `type: optional "aws"`

              default: aws

            - `account_id: string`

            - `signed_principal: string`

              The AWS-signed ARN of the IAM principal that requested the token.

          - `Azure object`

            Asserting party: the Azure subscription the organization is bound to.

            - `type: optional "azure"`

              default: azure

            - `subscription_id: string`

          - `Gcp object`

            Asserting party: the GCP project the organization is bound to.

            - `type: optional "gcp"`

              default: gcp

            - `project_number: string`

          - `Oidc object`

            Asserting party: a customer-registered OIDC federation issuer.

            - `type: optional "oidc"`

              default: oidc

            - `issuer: optional string or null`

              The federation issuer's URL. Null when the presented credential failed verification.

        - `ip_address: optional string or null`

        - `subject: optional string or null`

          The provider's verified identifier for the caller; its form depends on the provider.

        - `user_agent: optional string or null`

      - `AttestedDeviceActor object`

        An attested mobile device authenticated via Apple App Attest.

        - `type: optional "attested_device_actor"`

          default: attested_device_actor

        - `external_client_id: string`

        - `kid_hash: string`

        - `ip_address: optional string or null`

        - `user_agent: optional string or null`

    - `id: optional string`

      Unique identifier for the activity e.g. 'activity_abcd1234'

    - `created_at: optional string`

      When this activity occurred.

      format: date-time

    - `organization_id: optional string or null`

      Organization ID this activity is associated with

    - `organization_uuid: optional string or null`

      Organization UUID where the activity occurred. Null when the activity is not tied to an organization (for example, login and logout events or calls to the Compliance API).

  - `PlatformUserProfileDeleted object`

    A user profile was deleted.

    - `type: optional "platform_user_profile_deleted"`

      default: platform_user_profile_deleted

    - `actor: APIActor or UserActor or UnauthenticatedUserActor or 9 more`

      - `APIActor object`

        - `type: optional "api_actor"`

          default: api_actor

        - `api_key_id: string`

        - `ip_address: string`

        - `user_agent: string`

      - `UserActor object`

        - `type: optional "user_actor"`

          default: user_actor

        - `email_address: string`

          format: email

        - `ip_address: string`

        - `user_agent: string`

        - `user_id: string`

      - `UnauthenticatedUserActor object`

        - `type: optional "unauthenticated_user_actor"`

          default: unauthenticated_user_actor

        - `ip_address: string`

        - `user_agent: string`

        - `unauthenticated_email_address: optional string or null`

          format: email

      - `AnthropicActor object`

        - `type: optional "anthropic_actor"`

          default: anthropic_actor

        - `email_address: optional string or null`

          format: email

      - `SystemActor object`

        Automated background processing performed by Anthropic systems, acting
        without a user or customer credential.

        - `type: optional "system_actor"`

          default: system_actor

        - `service: optional string or null`

          Name of the automated process that performed the action, when known.

      - `AgentActor object`

        An agent acting under its own identity rather than a user's.

        - `type: optional "agent_actor"`

          default: agent_actor

        - `agent_id: string`

          The agent's ID, such as "cagt_01HX...".

      - `AdminAPIKeyActor object`

        - `type: optional "admin_api_key_actor"`

          default: admin_api_key_actor

        - `admin_api_key_id: string`

        - `ip_address: string`

        - `user_agent: string`

      - `ServiceAccountActor object`

        - `type: optional "service_account_actor"`

          default: service_account_actor

        - `ip_address: string`

        - `service_account_id: string`

        - `user_agent: string`

      - `ScimDirectorySyncActor object`

        - `type: optional "scim_directory_sync_actor"`

          default: scim_directory_sync_actor

        - `directory_id: string`

        - `workos_event_id: string`

        - `idp_connection_type: optional string or null`

      - `FederatedIdentityActor object`

        A federated external workload authenticated via a verified OIDC token.

        Carries the verified issuer, subject, and audience claims from the
        presented JWT.

        - `type: optional "federated_identity_actor"`

          default: federated_identity_actor

        - `issuer: string`

        - `subject: string`

        - `audience: optional array of string`

        - `ip_address: optional string or null`

        - `user_agent: optional string or null`

      - `FederatedActor object`

        An external identity asserted by a trusted provider — a cloud-provider
        gateway or a customer-registered federation issuer — acting without an
        Anthropic-provisioned account or service account.

        - `type: optional "federated_actor"`

          default: federated_actor

        - `provider: Aws or Azure or Gcp or Oidc`

          - `Aws object`

            Asserting party: the AWS account the organization is bound to.

            - `type: optional "aws"`

              default: aws

            - `account_id: string`

            - `signed_principal: string`

              The AWS-signed ARN of the IAM principal that requested the token.

          - `Azure object`

            Asserting party: the Azure subscription the organization is bound to.

            - `type: optional "azure"`

              default: azure

            - `subscription_id: string`

          - `Gcp object`

            Asserting party: the GCP project the organization is bound to.

            - `type: optional "gcp"`

              default: gcp

            - `project_number: string`

          - `Oidc object`

            Asserting party: a customer-registered OIDC federation issuer.

            - `type: optional "oidc"`

              default: oidc

            - `issuer: optional string or null`

              The federation issuer's URL. Null when the presented credential failed verification.

        - `ip_address: optional string or null`

        - `subject: optional string or null`

          The provider's verified identifier for the caller; its form depends on the provider.

        - `user_agent: optional string or null`

      - `AttestedDeviceActor object`

        An attested mobile device authenticated via Apple App Attest.

        - `type: optional "attested_device_actor"`

          default: attested_device_actor

        - `external_client_id: string`

        - `kid_hash: string`

        - `ip_address: optional string or null`

        - `user_agent: optional string or null`

    - `user_profile_id: string`

      Tagged ID of the deleted user profile

    - `id: optional string`

      Unique identifier for the activity e.g. 'activity_abcd1234'

    - `created_at: optional string`

      When this activity occurred.

      format: date-time

    - `organization_id: optional string or null`

      Organization ID this activity is associated with

    - `organization_uuid: optional string or null`

      Organization UUID where the activity occurred. Null when the activity is not tied to an organization (for example, login and logout events or calls to the Compliance API).

  - `PlatformUserProfileGoogleManagedDataControlsUpdated object`

    The Google-managed data controls of a user profile were updated.

    - `type: optional "platform_user_profile_google_managed_data_controls_updated"`

      default: platform_user_profile_google_managed_data_controls_updated

    - `actor: APIActor or UserActor or UnauthenticatedUserActor or 9 more`

      - `APIActor object`

        - `type: optional "api_actor"`

          default: api_actor

        - `api_key_id: string`

        - `ip_address: string`

        - `user_agent: string`

      - `UserActor object`

        - `type: optional "user_actor"`

          default: user_actor

        - `email_address: string`

          format: email

        - `ip_address: string`

        - `user_agent: string`

        - `user_id: string`

      - `UnauthenticatedUserActor object`

        - `type: optional "unauthenticated_user_actor"`

          default: unauthenticated_user_actor

        - `ip_address: string`

        - `user_agent: string`

        - `unauthenticated_email_address: optional string or null`

          format: email

      - `AnthropicActor object`

        - `type: optional "anthropic_actor"`

          default: anthropic_actor

        - `email_address: optional string or null`

          format: email

      - `SystemActor object`

        Automated background processing performed by Anthropic systems, acting
        without a user or customer credential.

        - `type: optional "system_actor"`

          default: system_actor

        - `service: optional string or null`

          Name of the automated process that performed the action, when known.

      - `AgentActor object`

        An agent acting under its own identity rather than a user's.

        - `type: optional "agent_actor"`

          default: agent_actor

        - `agent_id: string`

          The agent's ID, such as "cagt_01HX...".

      - `AdminAPIKeyActor object`

        - `type: optional "admin_api_key_actor"`

          default: admin_api_key_actor

        - `admin_api_key_id: string`

        - `ip_address: string`

        - `user_agent: string`

      - `ServiceAccountActor object`

        - `type: optional "service_account_actor"`

          default: service_account_actor

        - `ip_address: string`

        - `service_account_id: string`

        - `user_agent: string`

      - `ScimDirectorySyncActor object`

        - `type: optional "scim_directory_sync_actor"`

          default: scim_directory_sync_actor

        - `directory_id: string`

        - `workos_event_id: string`

        - `idp_connection_type: optional string or null`

      - `FederatedIdentityActor object`

        A federated external workload authenticated via a verified OIDC token.

        Carries the verified issuer, subject, and audience claims from the
        presented JWT.

        - `type: optional "federated_identity_actor"`

          default: federated_identity_actor

        - `issuer: string`

        - `subject: string`

        - `audience: optional array of string`

        - `ip_address: optional string or null`

        - `user_agent: optional string or null`

      - `FederatedActor object`

        An external identity asserted by a trusted provider — a cloud-provider
        gateway or a customer-registered federation issuer — acting without an
        Anthropic-provisioned account or service account.

        - `type: optional "federated_actor"`

          default: federated_actor

        - `provider: Aws or Azure or Gcp or Oidc`

          - `Aws object`

            Asserting party: the AWS account the organization is bound to.

            - `type: optional "aws"`

              default: aws

            - `account_id: string`

            - `signed_principal: string`

              The AWS-signed ARN of the IAM principal that requested the token.

          - `Azure object`

            Asserting party: the Azure subscription the organization is bound to.

            - `type: optional "azure"`

              default: azure

            - `subscription_id: string`

          - `Gcp object`

            Asserting party: the GCP project the organization is bound to.

            - `type: optional "gcp"`

              default: gcp

            - `project_number: string`

          - `Oidc object`

            Asserting party: a customer-registered OIDC federation issuer.

            - `type: optional "oidc"`

              default: oidc

            - `issuer: optional string or null`

              The federation issuer's URL. Null when the presented credential failed verification.

        - `ip_address: optional string or null`

        - `subject: optional string or null`

          The provider's verified identifier for the caller; its form depends on the provider.

        - `user_agent: optional string or null`

      - `AttestedDeviceActor object`

        An attested mobile device authenticated via Apple App Attest.

        - `type: optional "attested_device_actor"`

          default: attested_device_actor

        - `external_client_id: string`

        - `kid_hash: string`

        - `ip_address: optional string or null`

        - `user_agent: optional string or null`

    - `user_profile_id: string`

      Tagged ID of the user profile

    - `id: optional string`

      Unique identifier for the activity e.g. 'activity_abcd1234'

    - `created_at: optional string`

      When this activity occurred.

      format: date-time

    - `organization_id: optional string or null`

      Organization ID this activity is associated with

    - `organization_uuid: optional string or null`

      Organization UUID where the activity occurred. Null when the activity is not tied to an organization (for example, login and logout events or calls to the Compliance API).

    - `updates: optional array of object`

      The changes applied in this update

      - `type: "cmek_external_key_id" or "storage_bucket" or "unspecified"`

        The setting that changed

        - `"cmek_external_key_id"`

          The customer-managed encryption key configured for the region changed. `previous_value` and `current_value` are the IDs of the old and new External Keys.

        - `"storage_bucket"`

          The Cloud Storage bucket configured for the region changed. `previous_value` and `current_value` are the numbers of the Google Cloud projects that hold the old and new buckets, and are equal when both buckets are in one project.

        - `"unspecified"`

          Not used. No activity is recorded with this value.

      - `region: string`

        Region code the setting applies to, for example `us`

      - `current_value: optional string or null`

        Setting value immediately after this change; absent when the region has no value

      - `previous_value: optional string or null`

        Setting value immediately before this change; absent when the region had no value

  - `PlatformVaultArchived object`

    A vault was archived on the API platform. Credentials stored in the vault were archived with it.

    - `type: optional "platform_vault_archived"`

      default: platform_vault_archived

    - `actor: APIActor or UserActor or UnauthenticatedUserActor or 9 more`

      - `APIActor object`

        - `type: optional "api_actor"`

          default: api_actor

        - `api_key_id: string`

        - `ip_address: string`

        - `user_agent: string`

      - `UserActor object`

        - `type: optional "user_actor"`

          default: user_actor

        - `email_address: string`

          format: email

        - `ip_address: string`

        - `user_agent: string`

        - `user_id: string`

      - `UnauthenticatedUserActor object`

        - `type: optional "unauthenticated_user_actor"`

          default: unauthenticated_user_actor

        - `ip_address: string`

        - `user_agent: string`

        - `unauthenticated_email_address: optional string or null`

          format: email

      - `AnthropicActor object`

        - `type: optional "anthropic_actor"`

          default: anthropic_actor

        - `email_address: optional string or null`

          format: email

      - `SystemActor object`

        Automated background processing performed by Anthropic systems, acting
        without a user or customer credential.

        - `type: optional "system_actor"`

          default: system_actor

        - `service: optional string or null`

          Name of the automated process that performed the action, when known.

      - `AgentActor object`

        An agent acting under its own identity rather than a user's.

        - `type: optional "agent_actor"`

          default: agent_actor

        - `agent_id: string`

          The agent's ID, such as "cagt_01HX...".

      - `AdminAPIKeyActor object`

        - `type: optional "admin_api_key_actor"`

          default: admin_api_key_actor

        - `admin_api_key_id: string`

        - `ip_address: string`

        - `user_agent: string`

      - `ServiceAccountActor object`

        - `type: optional "service_account_actor"`

          default: service_account_actor

        - `ip_address: string`

        - `service_account_id: string`

        - `user_agent: string`

      - `ScimDirectorySyncActor object`

        - `type: optional "scim_directory_sync_actor"`

          default: scim_directory_sync_actor

        - `directory_id: string`

        - `workos_event_id: string`

        - `idp_connection_type: optional string or null`

      - `FederatedIdentityActor object`

        A federated external workload authenticated via a verified OIDC token.

        Carries the verified issuer, subject, and audience claims from the
        presented JWT.

        - `type: optional "federated_identity_actor"`

          default: federated_identity_actor

        - `issuer: string`

        - `subject: string`

        - `audience: optional array of string`

        - `ip_address: optional string or null`

        - `user_agent: optional string or null`

      - `FederatedActor object`

        An external identity asserted by a trusted provider — a cloud-provider
        gateway or a customer-registered federation issuer — acting without an
        Anthropic-provisioned account or service account.

        - `type: optional "federated_actor"`

          default: federated_actor

        - `provider: Aws or Azure or Gcp or Oidc`

          - `Aws object`

            Asserting party: the AWS account the organization is bound to.

            - `type: optional "aws"`

              default: aws

            - `account_id: string`

            - `signed_principal: string`

              The AWS-signed ARN of the IAM principal that requested the token.

          - `Azure object`

            Asserting party: the Azure subscription the organization is bound to.

            - `type: optional "azure"`

              default: azure

            - `subscription_id: string`

          - `Gcp object`

            Asserting party: the GCP project the organization is bound to.

            - `type: optional "gcp"`

              default: gcp

            - `project_number: string`

          - `Oidc object`

            Asserting party: a customer-registered OIDC federation issuer.

            - `type: optional "oidc"`

              default: oidc

            - `issuer: optional string or null`

              The federation issuer's URL. Null when the presented credential failed verification.

        - `ip_address: optional string or null`

        - `subject: optional string or null`

          The provider's verified identifier for the caller; its form depends on the provider.

        - `user_agent: optional string or null`

      - `AttestedDeviceActor object`

        An attested mobile device authenticated via Apple App Attest.

        - `type: optional "attested_device_actor"`

          default: attested_device_actor

        - `external_client_id: string`

        - `kid_hash: string`

        - `ip_address: optional string or null`

        - `user_agent: optional string or null`

    - `vault_id: string`

      The vault that was archived, e.g. "vlt_01HX...".

    - `id: optional string`

      Unique identifier for the activity e.g. 'activity_abcd1234'

    - `created_at: optional string`

      When this activity occurred.

      format: date-time

    - `organization_id: optional string or null`

      Organization ID this activity is associated with

    - `organization_uuid: optional string or null`

      Organization UUID where the activity occurred. Null when the activity is not tied to an organization (for example, login and logout events or calls to the Compliance API).

    - `workspace_id: optional string or null`

      Tagged ID of the workspace the vault belongs to, e.g. "wrkspc_01HX...".

  - `PlatformVaultCreated object`

    A vault was created on the API platform. Vaults are workspace-scoped containers that store credentials that agents use to access external tools.

    - `type: optional "platform_vault_created"`

      default: platform_vault_created

    - `actor: APIActor or UserActor or UnauthenticatedUserActor or 9 more`

      - `APIActor object`

        - `type: optional "api_actor"`

          default: api_actor

        - `api_key_id: string`

        - `ip_address: string`

        - `user_agent: string`

      - `UserActor object`

        - `type: optional "user_actor"`

          default: user_actor

        - `email_address: string`

          format: email

        - `ip_address: string`

        - `user_agent: string`

        - `user_id: string`

      - `UnauthenticatedUserActor object`

        - `type: optional "unauthenticated_user_actor"`

          default: unauthenticated_user_actor

        - `ip_address: string`

        - `user_agent: string`

        - `unauthenticated_email_address: optional string or null`

          format: email

      - `AnthropicActor object`

        - `type: optional "anthropic_actor"`

          default: anthropic_actor

        - `email_address: optional string or null`

          format: email

      - `SystemActor object`

        Automated background processing performed by Anthropic systems, acting
        without a user or customer credential.

        - `type: optional "system_actor"`

          default: system_actor

        - `service: optional string or null`

          Name of the automated process that performed the action, when known.

      - `AgentActor object`

        An agent acting under its own identity rather than a user's.

        - `type: optional "agent_actor"`

          default: agent_actor

        - `agent_id: string`

          The agent's ID, such as "cagt_01HX...".

      - `AdminAPIKeyActor object`

        - `type: optional "admin_api_key_actor"`

          default: admin_api_key_actor

        - `admin_api_key_id: string`

        - `ip_address: string`

        - `user_agent: string`

      - `ServiceAccountActor object`

        - `type: optional "service_account_actor"`

          default: service_account_actor

        - `ip_address: string`

        - `service_account_id: string`

        - `user_agent: string`

      - `ScimDirectorySyncActor object`

        - `type: optional "scim_directory_sync_actor"`

          default: scim_directory_sync_actor

        - `directory_id: string`

        - `workos_event_id: string`

        - `idp_connection_type: optional string or null`

      - `FederatedIdentityActor object`

        A federated external workload authenticated via a verified OIDC token.

        Carries the verified issuer, subject, and audience claims from the
        presented JWT.

        - `type: optional "federated_identity_actor"`

          default: federated_identity_actor

        - `issuer: string`

        - `subject: string`

        - `audience: optional array of string`

        - `ip_address: optional string or null`

        - `user_agent: optional string or null`

      - `FederatedActor object`

        An external identity asserted by a trusted provider — a cloud-provider
        gateway or a customer-registered federation issuer — acting without an
        Anthropic-provisioned account or service account.

        - `type: optional "federated_actor"`

          default: federated_actor

        - `provider: Aws or Azure or Gcp or Oidc`

          - `Aws object`

            Asserting party: the AWS account the organization is bound to.

            - `type: optional "aws"`

              default: aws

            - `account_id: string`

            - `signed_principal: string`

              The AWS-signed ARN of the IAM principal that requested the token.

          - `Azure object`

            Asserting party: the Azure subscription the organization is bound to.

            - `type: optional "azure"`

              default: azure

            - `subscription_id: string`

          - `Gcp object`

            Asserting party: the GCP project the organization is bound to.

            - `type: optional "gcp"`

              default: gcp

            - `project_number: string`

          - `Oidc object`

            Asserting party: a customer-registered OIDC federation issuer.

            - `type: optional "oidc"`

              default: oidc

            - `issuer: optional string or null`

              The federation issuer's URL. Null when the presented credential failed verification.

        - `ip_address: optional string or null`

        - `subject: optional string or null`

          The provider's verified identifier for the caller; its form depends on the provider.

        - `user_agent: optional string or null`

      - `AttestedDeviceActor object`

        An attested mobile device authenticated via Apple App Attest.

        - `type: optional "attested_device_actor"`

          default: attested_device_actor

        - `external_client_id: string`

        - `kid_hash: string`

        - `ip_address: optional string or null`

        - `user_agent: optional string or null`

    - `vault_id: string`

      The vault that was created, e.g. "vlt_01HX...".

    - `id: optional string`

      Unique identifier for the activity e.g. 'activity_abcd1234'

    - `created_at: optional string`

      When this activity occurred.

      format: date-time

    - `organization_id: optional string or null`

      Organization ID this activity is associated with

    - `organization_uuid: optional string or null`

      Organization UUID where the activity occurred. Null when the activity is not tied to an organization (for example, login and logout events or calls to the Compliance API).

    - `workspace_id: optional string or null`

      Tagged ID of the workspace the vault belongs to, e.g. "wrkspc_01HX...".

  - `PlatformVaultCredentialArchived object`

    A vault credential was archived on the API platform.

    - `type: optional "platform_vault_credential_archived"`

      default: platform_vault_credential_archived

    - `actor: APIActor or UserActor or UnauthenticatedUserActor or 9 more`

      - `APIActor object`

        - `type: optional "api_actor"`

          default: api_actor

        - `api_key_id: string`

        - `ip_address: string`

        - `user_agent: string`

      - `UserActor object`

        - `type: optional "user_actor"`

          default: user_actor

        - `email_address: string`

          format: email

        - `ip_address: string`

        - `user_agent: string`

        - `user_id: string`

      - `UnauthenticatedUserActor object`

        - `type: optional "unauthenticated_user_actor"`

          default: unauthenticated_user_actor

        - `ip_address: string`

        - `user_agent: string`

        - `unauthenticated_email_address: optional string or null`

          format: email

      - `AnthropicActor object`

        - `type: optional "anthropic_actor"`

          default: anthropic_actor

        - `email_address: optional string or null`

          format: email

      - `SystemActor object`

        Automated background processing performed by Anthropic systems, acting
        without a user or customer credential.

        - `type: optional "system_actor"`

          default: system_actor

        - `service: optional string or null`

          Name of the automated process that performed the action, when known.

      - `AgentActor object`

        An agent acting under its own identity rather than a user's.

        - `type: optional "agent_actor"`

          default: agent_actor

        - `agent_id: string`

          The agent's ID, such as "cagt_01HX...".

      - `AdminAPIKeyActor object`

        - `type: optional "admin_api_key_actor"`

          default: admin_api_key_actor

        - `admin_api_key_id: string`

        - `ip_address: string`

        - `user_agent: string`

      - `ServiceAccountActor object`

        - `type: optional "service_account_actor"`

          default: service_account_actor

        - `ip_address: string`

        - `service_account_id: string`

        - `user_agent: string`

      - `ScimDirectorySyncActor object`

        - `type: optional "scim_directory_sync_actor"`

          default: scim_directory_sync_actor

        - `directory_id: string`

        - `workos_event_id: string`

        - `idp_connection_type: optional string or null`

      - `FederatedIdentityActor object`

        A federated external workload authenticated via a verified OIDC token.

        Carries the verified issuer, subject, and audience claims from the
        presented JWT.

        - `type: optional "federated_identity_actor"`

          default: federated_identity_actor

        - `issuer: string`

        - `subject: string`

        - `audience: optional array of string`

        - `ip_address: optional string or null`

        - `user_agent: optional string or null`

      - `FederatedActor object`

        An external identity asserted by a trusted provider — a cloud-provider
        gateway or a customer-registered federation issuer — acting without an
        Anthropic-provisioned account or service account.

        - `type: optional "federated_actor"`

          default: federated_actor

        - `provider: Aws or Azure or Gcp or Oidc`

          - `Aws object`

            Asserting party: the AWS account the organization is bound to.

            - `type: optional "aws"`

              default: aws

            - `account_id: string`

            - `signed_principal: string`

              The AWS-signed ARN of the IAM principal that requested the token.

          - `Azure object`

            Asserting party: the Azure subscription the organization is bound to.

            - `type: optional "azure"`

              default: azure

            - `subscription_id: string`

          - `Gcp object`

            Asserting party: the GCP project the organization is bound to.

            - `type: optional "gcp"`

              default: gcp

            - `project_number: string`

          - `Oidc object`

            Asserting party: a customer-registered OIDC federation issuer.

            - `type: optional "oidc"`

              default: oidc

            - `issuer: optional string or null`

              The federation issuer's URL. Null when the presented credential failed verification.

        - `ip_address: optional string or null`

        - `subject: optional string or null`

          The provider's verified identifier for the caller; its form depends on the provider.

        - `user_agent: optional string or null`

      - `AttestedDeviceActor object`

        An attested mobile device authenticated via Apple App Attest.

        - `type: optional "attested_device_actor"`

          default: attested_device_actor

        - `external_client_id: string`

        - `kid_hash: string`

        - `ip_address: optional string or null`

        - `user_agent: optional string or null`

    - `credential_id: string`

      The credential that was archived, e.g. "vcrd_01HX...".

    - `vault_id: string`

      The vault the credential belongs to, e.g. "vlt_01HX...".

    - `id: optional string`

      Unique identifier for the activity e.g. 'activity_abcd1234'

    - `created_at: optional string`

      When this activity occurred.

      format: date-time

    - `organization_id: optional string or null`

      Organization ID this activity is associated with

    - `organization_uuid: optional string or null`

      Organization UUID where the activity occurred. Null when the activity is not tied to an organization (for example, login and logout events or calls to the Compliance API).

    - `workspace_id: optional string or null`

      Tagged ID of the workspace the vault belongs to, e.g. "wrkspc_01HX...".

  - `PlatformVaultCredentialCreated object`

    A credential was added to a vault on the API platform.

    - `type: optional "platform_vault_credential_created"`

      default: platform_vault_credential_created

    - `actor: APIActor or UserActor or UnauthenticatedUserActor or 9 more`

      - `APIActor object`

        - `type: optional "api_actor"`

          default: api_actor

        - `api_key_id: string`

        - `ip_address: string`

        - `user_agent: string`

      - `UserActor object`

        - `type: optional "user_actor"`

          default: user_actor

        - `email_address: string`

          format: email

        - `ip_address: string`

        - `user_agent: string`

        - `user_id: string`

      - `UnauthenticatedUserActor object`

        - `type: optional "unauthenticated_user_actor"`

          default: unauthenticated_user_actor

        - `ip_address: string`

        - `user_agent: string`

        - `unauthenticated_email_address: optional string or null`

          format: email

      - `AnthropicActor object`

        - `type: optional "anthropic_actor"`

          default: anthropic_actor

        - `email_address: optional string or null`

          format: email

      - `SystemActor object`

        Automated background processing performed by Anthropic systems, acting
        without a user or customer credential.

        - `type: optional "system_actor"`

          default: system_actor

        - `service: optional string or null`

          Name of the automated process that performed the action, when known.

      - `AgentActor object`

        An agent acting under its own identity rather than a user's.

        - `type: optional "agent_actor"`

          default: agent_actor

        - `agent_id: string`

          The agent's ID, such as "cagt_01HX...".

      - `AdminAPIKeyActor object`

        - `type: optional "admin_api_key_actor"`

          default: admin_api_key_actor

        - `admin_api_key_id: string`

        - `ip_address: string`

        - `user_agent: string`

      - `ServiceAccountActor object`

        - `type: optional "service_account_actor"`

          default: service_account_actor

        - `ip_address: string`

        - `service_account_id: string`

        - `user_agent: string`

      - `ScimDirectorySyncActor object`

        - `type: optional "scim_directory_sync_actor"`

          default: scim_directory_sync_actor

        - `directory_id: string`

        - `workos_event_id: string`

        - `idp_connection_type: optional string or null`

      - `FederatedIdentityActor object`

        A federated external workload authenticated via a verified OIDC token.

        Carries the verified issuer, subject, and audience claims from the
        presented JWT.

        - `type: optional "federated_identity_actor"`

          default: federated_identity_actor

        - `issuer: string`

        - `subject: string`

        - `audience: optional array of string`

        - `ip_address: optional string or null`

        - `user_agent: optional string or null`

      - `FederatedActor object`

        An external identity asserted by a trusted provider — a cloud-provider
        gateway or a customer-registered federation issuer — acting without an
        Anthropic-provisioned account or service account.

        - `type: optional "federated_actor"`

          default: federated_actor

        - `provider: Aws or Azure or Gcp or Oidc`

          - `Aws object`

            Asserting party: the AWS account the organization is bound to.

            - `type: optional "aws"`

              default: aws

            - `account_id: string`

            - `signed_principal: string`

              The AWS-signed ARN of the IAM principal that requested the token.

          - `Azure object`

            Asserting party: the Azure subscription the organization is bound to.

            - `type: optional "azure"`

              default: azure

            - `subscription_id: string`

          - `Gcp object`

            Asserting party: the GCP project the organization is bound to.

            - `type: optional "gcp"`

              default: gcp

            - `project_number: string`

          - `Oidc object`

            Asserting party: a customer-registered OIDC federation issuer.

            - `type: optional "oidc"`

              default: oidc

            - `issuer: optional string or null`

              The federation issuer's URL. Null when the presented credential failed verification.

        - `ip_address: optional string or null`

        - `subject: optional string or null`

          The provider's verified identifier for the caller; its form depends on the provider.

        - `user_agent: optional string or null`

      - `AttestedDeviceActor object`

        An attested mobile device authenticated via Apple App Attest.

        - `type: optional "attested_device_actor"`

          default: attested_device_actor

        - `external_client_id: string`

        - `kid_hash: string`

        - `ip_address: optional string or null`

        - `user_agent: optional string or null`

    - `credential_id: string`

      The credential that was created, e.g. "vcrd_01HX...".

    - `vault_id: string`

      The vault the credential belongs to, e.g. "vlt_01HX...".

    - `id: optional string`

      Unique identifier for the activity e.g. 'activity_abcd1234'

    - `created_at: optional string`

      When this activity occurred.

      format: date-time

    - `organization_id: optional string or null`

      Organization ID this activity is associated with

    - `organization_uuid: optional string or null`

      Organization UUID where the activity occurred. Null when the activity is not tied to an organization (for example, login and logout events or calls to the Compliance API).

    - `workspace_id: optional string or null`

      Tagged ID of the workspace the vault belongs to, e.g. "wrkspc_01HX...".

  - `PlatformVaultCredentialDeleted object`

    A vault credential was permanently deleted on the API platform.

    - `type: optional "platform_vault_credential_deleted"`

      default: platform_vault_credential_deleted

    - `actor: APIActor or UserActor or UnauthenticatedUserActor or 9 more`

      - `APIActor object`

        - `type: optional "api_actor"`

          default: api_actor

        - `api_key_id: string`

        - `ip_address: string`

        - `user_agent: string`

      - `UserActor object`

        - `type: optional "user_actor"`

          default: user_actor

        - `email_address: string`

          format: email

        - `ip_address: string`

        - `user_agent: string`

        - `user_id: string`

      - `UnauthenticatedUserActor object`

        - `type: optional "unauthenticated_user_actor"`

          default: unauthenticated_user_actor

        - `ip_address: string`

        - `user_agent: string`

        - `unauthenticated_email_address: optional string or null`

          format: email

      - `AnthropicActor object`

        - `type: optional "anthropic_actor"`

          default: anthropic_actor

        - `email_address: optional string or null`

          format: email

      - `SystemActor object`

        Automated background processing performed by Anthropic systems, acting
        without a user or customer credential.

        - `type: optional "system_actor"`

          default: system_actor

        - `service: optional string or null`

          Name of the automated process that performed the action, when known.

      - `AgentActor object`

        An agent acting under its own identity rather than a user's.

        - `type: optional "agent_actor"`

          default: agent_actor

        - `agent_id: string`

          The agent's ID, such as "cagt_01HX...".

      - `AdminAPIKeyActor object`

        - `type: optional "admin_api_key_actor"`

          default: admin_api_key_actor

        - `admin_api_key_id: string`

        - `ip_address: string`

        - `user_agent: string`

      - `ServiceAccountActor object`

        - `type: optional "service_account_actor"`

          default: service_account_actor

        - `ip_address: string`

        - `service_account_id: string`

        - `user_agent: string`

      - `ScimDirectorySyncActor object`

        - `type: optional "scim_directory_sync_actor"`

          default: scim_directory_sync_actor

        - `directory_id: string`

        - `workos_event_id: string`

        - `idp_connection_type: optional string or null`

      - `FederatedIdentityActor object`

        A federated external workload authenticated via a verified OIDC token.

        Carries the verified issuer, subject, and audience claims from the
        presented JWT.

        - `type: optional "federated_identity_actor"`

          default: federated_identity_actor

        - `issuer: string`

        - `subject: string`

        - `audience: optional array of string`

        - `ip_address: optional string or null`

        - `user_agent: optional string or null`

      - `FederatedActor object`

        An external identity asserted by a trusted provider — a cloud-provider
        gateway or a customer-registered federation issuer — acting without an
        Anthropic-provisioned account or service account.

        - `type: optional "federated_actor"`

          default: federated_actor

        - `provider: Aws or Azure or Gcp or Oidc`

          - `Aws object`

            Asserting party: the AWS account the organization is bound to.

            - `type: optional "aws"`

              default: aws

            - `account_id: string`

            - `signed_principal: string`

              The AWS-signed ARN of the IAM principal that requested the token.

          - `Azure object`

            Asserting party: the Azure subscription the organization is bound to.

            - `type: optional "azure"`

              default: azure

            - `subscription_id: string`

          - `Gcp object`

            Asserting party: the GCP project the organization is bound to.

            - `type: optional "gcp"`

              default: gcp

            - `project_number: string`

          - `Oidc object`

            Asserting party: a customer-registered OIDC federation issuer.

            - `type: optional "oidc"`

              default: oidc

            - `issuer: optional string or null`

              The federation issuer's URL. Null when the presented credential failed verification.

        - `ip_address: optional string or null`

        - `subject: optional string or null`

          The provider's verified identifier for the caller; its form depends on the provider.

        - `user_agent: optional string or null`

      - `AttestedDeviceActor object`

        An attested mobile device authenticated via Apple App Attest.

        - `type: optional "attested_device_actor"`

          default: attested_device_actor

        - `external_client_id: string`

        - `kid_hash: string`

        - `ip_address: optional string or null`

        - `user_agent: optional string or null`

    - `credential_id: string`

      The credential that was deleted, e.g. "vcrd_01HX...".

    - `vault_id: string`

      The vault the credential belonged to, e.g. "vlt_01HX...".

    - `id: optional string`

      Unique identifier for the activity e.g. 'activity_abcd1234'

    - `created_at: optional string`

      When this activity occurred.

      format: date-time

    - `organization_id: optional string or null`

      Organization ID this activity is associated with

    - `organization_uuid: optional string or null`

      Organization UUID where the activity occurred. Null when the activity is not tied to an organization (for example, login and logout events or calls to the Compliance API).

    - `workspace_id: optional string or null`

      Tagged ID of the workspace the vault belongs to, e.g. "wrkspc_01HX...".

  - `PlatformVaultCredentialUpdated object`

    A vault credential's settings were updated on the API platform.

    - `type: optional "platform_vault_credential_updated"`

      default: platform_vault_credential_updated

    - `actor: APIActor or UserActor or UnauthenticatedUserActor or 9 more`

      - `APIActor object`

        - `type: optional "api_actor"`

          default: api_actor

        - `api_key_id: string`

        - `ip_address: string`

        - `user_agent: string`

      - `UserActor object`

        - `type: optional "user_actor"`

          default: user_actor

        - `email_address: string`

          format: email

        - `ip_address: string`

        - `user_agent: string`

        - `user_id: string`

      - `UnauthenticatedUserActor object`

        - `type: optional "unauthenticated_user_actor"`

          default: unauthenticated_user_actor

        - `ip_address: string`

        - `user_agent: string`

        - `unauthenticated_email_address: optional string or null`

          format: email

      - `AnthropicActor object`

        - `type: optional "anthropic_actor"`

          default: anthropic_actor

        - `email_address: optional string or null`

          format: email

      - `SystemActor object`

        Automated background processing performed by Anthropic systems, acting
        without a user or customer credential.

        - `type: optional "system_actor"`

          default: system_actor

        - `service: optional string or null`

          Name of the automated process that performed the action, when known.

      - `AgentActor object`

        An agent acting under its own identity rather than a user's.

        - `type: optional "agent_actor"`

          default: agent_actor

        - `agent_id: string`

          The agent's ID, such as "cagt_01HX...".

      - `AdminAPIKeyActor object`

        - `type: optional "admin_api_key_actor"`

          default: admin_api_key_actor

        - `admin_api_key_id: string`

        - `ip_address: string`

        - `user_agent: string`

      - `ServiceAccountActor object`

        - `type: optional "service_account_actor"`

          default: service_account_actor

        - `ip_address: string`

        - `service_account_id: string`

        - `user_agent: string`

      - `ScimDirectorySyncActor object`

        - `type: optional "scim_directory_sync_actor"`

          default: scim_directory_sync_actor

        - `directory_id: string`

        - `workos_event_id: string`

        - `idp_connection_type: optional string or null`

      - `FederatedIdentityActor object`

        A federated external workload authenticated via a verified OIDC token.

        Carries the verified issuer, subject, and audience claims from the
        presented JWT.

        - `type: optional "federated_identity_actor"`

          default: federated_identity_actor

        - `issuer: string`

        - `subject: string`

        - `audience: optional array of string`

        - `ip_address: optional string or null`

        - `user_agent: optional string or null`

      - `FederatedActor object`

        An external identity asserted by a trusted provider — a cloud-provider
        gateway or a customer-registered federation issuer — acting without an
        Anthropic-provisioned account or service account.

        - `type: optional "federated_actor"`

          default: federated_actor

        - `provider: Aws or Azure or Gcp or Oidc`

          - `Aws object`

            Asserting party: the AWS account the organization is bound to.

            - `type: optional "aws"`

              default: aws

            - `account_id: string`

            - `signed_principal: string`

              The AWS-signed ARN of the IAM principal that requested the token.

          - `Azure object`

            Asserting party: the Azure subscription the organization is bound to.

            - `type: optional "azure"`

              default: azure

            - `subscription_id: string`

          - `Gcp object`

            Asserting party: the GCP project the organization is bound to.

            - `type: optional "gcp"`

              default: gcp

            - `project_number: string`

          - `Oidc object`

            Asserting party: a customer-registered OIDC federation issuer.

            - `type: optional "oidc"`

              default: oidc

            - `issuer: optional string or null`

              The federation issuer's URL. Null when the presented credential failed verification.

        - `ip_address: optional string or null`

        - `subject: optional string or null`

          The provider's verified identifier for the caller; its form depends on the provider.

        - `user_agent: optional string or null`

      - `AttestedDeviceActor object`

        An attested mobile device authenticated via Apple App Attest.

        - `type: optional "attested_device_actor"`

          default: attested_device_actor

        - `external_client_id: string`

        - `kid_hash: string`

        - `ip_address: optional string or null`

        - `user_agent: optional string or null`

    - `credential_id: string`

      The credential that was updated, e.g. "vcrd_01HX...".

    - `vault_id: string`

      The vault the credential belongs to, e.g. "vlt_01HX...".

    - `id: optional string`

      Unique identifier for the activity e.g. 'activity_abcd1234'

    - `created_at: optional string`

      When this activity occurred.

      format: date-time

    - `organization_id: optional string or null`

      Organization ID this activity is associated with

    - `organization_uuid: optional string or null`

      Organization UUID where the activity occurred. Null when the activity is not tied to an organization (for example, login and logout events or calls to the Compliance API).

    - `updated_fields: optional array of string`

      Names of the settings included in the update, e.g. "display_name", "metadata", "auth". Values are not recorded.

    - `workspace_id: optional string or null`

      Tagged ID of the workspace the vault belongs to, e.g. "wrkspc_01HX...".

  - `PlatformVaultDeleted object`

    A vault was permanently deleted on the API platform. Credentials stored in the vault were deleted with it.

    - `type: optional "platform_vault_deleted"`

      default: platform_vault_deleted

    - `actor: APIActor or UserActor or UnauthenticatedUserActor or 9 more`

      - `APIActor object`

        - `type: optional "api_actor"`

          default: api_actor

        - `api_key_id: string`

        - `ip_address: string`

        - `user_agent: string`

      - `UserActor object`

        - `type: optional "user_actor"`

          default: user_actor

        - `email_address: string`

          format: email

        - `ip_address: string`

        - `user_agent: string`

        - `user_id: string`

      - `UnauthenticatedUserActor object`

        - `type: optional "unauthenticated_user_actor"`

          default: unauthenticated_user_actor

        - `ip_address: string`

        - `user_agent: string`

        - `unauthenticated_email_address: optional string or null`

          format: email

      - `AnthropicActor object`

        - `type: optional "anthropic_actor"`

          default: anthropic_actor

        - `email_address: optional string or null`

          format: email

      - `SystemActor object`

        Automated background processing performed by Anthropic systems, acting
        without a user or customer credential.

        - `type: optional "system_actor"`

          default: system_actor

        - `service: optional string or null`

          Name of the automated process that performed the action, when known.

      - `AgentActor object`

        An agent acting under its own identity rather than a user's.

        - `type: optional "agent_actor"`

          default: agent_actor

        - `agent_id: string`

          The agent's ID, such as "cagt_01HX...".

      - `AdminAPIKeyActor object`

        - `type: optional "admin_api_key_actor"`

          default: admin_api_key_actor

        - `admin_api_key_id: string`

        - `ip_address: string`

        - `user_agent: string`

      - `ServiceAccountActor object`

        - `type: optional "service_account_actor"`

          default: service_account_actor

        - `ip_address: string`

        - `service_account_id: string`

        - `user_agent: string`

      - `ScimDirectorySyncActor object`

        - `type: optional "scim_directory_sync_actor"`

          default: scim_directory_sync_actor

        - `directory_id: string`

        - `workos_event_id: string`

        - `idp_connection_type: optional string or null`

      - `FederatedIdentityActor object`

        A federated external workload authenticated via a verified OIDC token.

        Carries the verified issuer, subject, and audience claims from the
        presented JWT.

        - `type: optional "federated_identity_actor"`

          default: federated_identity_actor

        - `issuer: string`

        - `subject: string`

        - `audience: optional array of string`

        - `ip_address: optional string or null`

        - `user_agent: optional string or null`

      - `FederatedActor object`

        An external identity asserted by a trusted provider — a cloud-provider
        gateway or a customer-registered federation issuer — acting without an
        Anthropic-provisioned account or service account.

        - `type: optional "federated_actor"`

          default: federated_actor

        - `provider: Aws or Azure or Gcp or Oidc`

          - `Aws object`

            Asserting party: the AWS account the organization is bound to.

            - `type: optional "aws"`

              default: aws

            - `account_id: string`

            - `signed_principal: string`

              The AWS-signed ARN of the IAM principal that requested the token.

          - `Azure object`

            Asserting party: the Azure subscription the organization is bound to.

            - `type: optional "azure"`

              default: azure

            - `subscription_id: string`

          - `Gcp object`

            Asserting party: the GCP project the organization is bound to.

            - `type: optional "gcp"`

              default: gcp

            - `project_number: string`

          - `Oidc object`

            Asserting party: a customer-registered OIDC federation issuer.

            - `type: optional "oidc"`

              default: oidc

            - `issuer: optional string or null`

              The federation issuer's URL. Null when the presented credential failed verification.

        - `ip_address: optional string or null`

        - `subject: optional string or null`

          The provider's verified identifier for the caller; its form depends on the provider.

        - `user_agent: optional string or null`

      - `AttestedDeviceActor object`

        An attested mobile device authenticated via Apple App Attest.

        - `type: optional "attested_device_actor"`

          default: attested_device_actor

        - `external_client_id: string`

        - `kid_hash: string`

        - `ip_address: optional string or null`

        - `user_agent: optional string or null`

    - `vault_id: string`

      The vault that was deleted, e.g. "vlt_01HX...".

    - `id: optional string`

      Unique identifier for the activity e.g. 'activity_abcd1234'

    - `created_at: optional string`

      When this activity occurred.

      format: date-time

    - `organization_id: optional string or null`

      Organization ID this activity is associated with

    - `organization_uuid: optional string or null`

      Organization UUID where the activity occurred. Null when the activity is not tied to an organization (for example, login and logout events or calls to the Compliance API).

    - `workspace_id: optional string or null`

      Tagged ID of the workspace the vault belongs to, e.g. "wrkspc_01HX...".

  - `PlatformVaultUpdated object`

    A vault's settings were updated on the API platform.

    - `type: optional "platform_vault_updated"`

      default: platform_vault_updated

    - `actor: APIActor or UserActor or UnauthenticatedUserActor or 9 more`

      - `APIActor object`

        - `type: optional "api_actor"`

          default: api_actor

        - `api_key_id: string`

        - `ip_address: string`

        - `user_agent: string`

      - `UserActor object`

        - `type: optional "user_actor"`

          default: user_actor

        - `email_address: string`

          format: email

        - `ip_address: string`

        - `user_agent: string`

        - `user_id: string`

      - `UnauthenticatedUserActor object`

        - `type: optional "unauthenticated_user_actor"`

          default: unauthenticated_user_actor

        - `ip_address: string`

        - `user_agent: string`

        - `unauthenticated_email_address: optional string or null`

          format: email

      - `AnthropicActor object`

        - `type: optional "anthropic_actor"`

          default: anthropic_actor

        - `email_address: optional string or null`

          format: email

      - `SystemActor object`

        Automated background processing performed by Anthropic systems, acting
        without a user or customer credential.

        - `type: optional "system_actor"`

          default: system_actor

        - `service: optional string or null`

          Name of the automated process that performed the action, when known.

      - `AgentActor object`

        An agent acting under its own identity rather than a user's.

        - `type: optional "agent_actor"`

          default: agent_actor

        - `agent_id: string`

          The agent's ID, such as "cagt_01HX...".

      - `AdminAPIKeyActor object`

        - `type: optional "admin_api_key_actor"`

          default: admin_api_key_actor

        - `admin_api_key_id: string`

        - `ip_address: string`

        - `user_agent: string`

      - `ServiceAccountActor object`

        - `type: optional "service_account_actor"`

          default: service_account_actor

        - `ip_address: string`

        - `service_account_id: string`

        - `user_agent: string`

      - `ScimDirectorySyncActor object`

        - `type: optional "scim_directory_sync_actor"`

          default: scim_directory_sync_actor

        - `directory_id: string`

        - `workos_event_id: string`

        - `idp_connection_type: optional string or null`

      - `FederatedIdentityActor object`

        A federated external workload authenticated via a verified OIDC token.

        Carries the verified issuer, subject, and audience claims from the
        presented JWT.

        - `type: optional "federated_identity_actor"`

          default: federated_identity_actor

        - `issuer: string`

        - `subject: string`

        - `audience: optional array of string`

        - `ip_address: optional string or null`

        - `user_agent: optional string or null`

      - `FederatedActor object`

        An external identity asserted by a trusted provider — a cloud-provider
        gateway or a customer-registered federation issuer — acting without an
        Anthropic-provisioned account or service account.

        - `type: optional "federated_actor"`

          default: federated_actor

        - `provider: Aws or Azure or Gcp or Oidc`

          - `Aws object`

            Asserting party: the AWS account the organization is bound to.

            - `type: optional "aws"`

              default: aws

            - `account_id: string`

            - `signed_principal: string`

              The AWS-signed ARN of the IAM principal that requested the token.

          - `Azure object`

            Asserting party: the Azure subscription the organization is bound to.

            - `type: optional "azure"`

              default: azure

            - `subscription_id: string`

          - `Gcp object`

            Asserting party: the GCP project the organization is bound to.

            - `type: optional "gcp"`

              default: gcp

            - `project_number: string`

          - `Oidc object`

            Asserting party: a customer-registered OIDC federation issuer.

            - `type: optional "oidc"`

              default: oidc

            - `issuer: optional string or null`

              The federation issuer's URL. Null when the presented credential failed verification.

        - `ip_address: optional string or null`

        - `subject: optional string or null`

          The provider's verified identifier for the caller; its form depends on the provider.

        - `user_agent: optional string or null`

      - `AttestedDeviceActor object`

        An attested mobile device authenticated via Apple App Attest.

        - `type: optional "attested_device_actor"`

          default: attested_device_actor

        - `external_client_id: string`

        - `kid_hash: string`

        - `ip_address: optional string or null`

        - `user_agent: optional string or null`

    - `vault_id: string`

      The vault that was updated, e.g. "vlt_01HX...".

    - `id: optional string`

      Unique identifier for the activity e.g. 'activity_abcd1234'

    - `created_at: optional string`

      When this activity occurred.

      format: date-time

    - `organization_id: optional string or null`

      Organization ID this activity is associated with

    - `organization_uuid: optional string or null`

      Organization UUID where the activity occurred. Null when the activity is not tied to an organization (for example, login and logout events or calls to the Compliance API).

    - `updated_fields: optional array of string`

      Names of the settings included in the update, e.g. "display_name", "metadata". Values are not recorded.

    - `workspace_id: optional string or null`

      Tagged ID of the workspace the vault belongs to, e.g. "wrkspc_01HX...".

  - `PlatformWebhookEndpointCreated object`

    A webhook endpoint was created.

    - `type: optional "platform_webhook_endpoint_created"`

      default: platform_webhook_endpoint_created

    - `actor: APIActor or UserActor or UnauthenticatedUserActor or 9 more`

      - `APIActor object`

        - `type: optional "api_actor"`

          default: api_actor

        - `api_key_id: string`

        - `ip_address: string`

        - `user_agent: string`

      - `UserActor object`

        - `type: optional "user_actor"`

          default: user_actor

        - `email_address: string`

          format: email

        - `ip_address: string`

        - `user_agent: string`

        - `user_id: string`

      - `UnauthenticatedUserActor object`

        - `type: optional "unauthenticated_user_actor"`

          default: unauthenticated_user_actor

        - `ip_address: string`

        - `user_agent: string`

        - `unauthenticated_email_address: optional string or null`

          format: email

      - `AnthropicActor object`

        - `type: optional "anthropic_actor"`

          default: anthropic_actor

        - `email_address: optional string or null`

          format: email

      - `SystemActor object`

        Automated background processing performed by Anthropic systems, acting
        without a user or customer credential.

        - `type: optional "system_actor"`

          default: system_actor

        - `service: optional string or null`

          Name of the automated process that performed the action, when known.

      - `AgentActor object`

        An agent acting under its own identity rather than a user's.

        - `type: optional "agent_actor"`

          default: agent_actor

        - `agent_id: string`

          The agent's ID, such as "cagt_01HX...".

      - `AdminAPIKeyActor object`

        - `type: optional "admin_api_key_actor"`

          default: admin_api_key_actor

        - `admin_api_key_id: string`

        - `ip_address: string`

        - `user_agent: string`

      - `ServiceAccountActor object`

        - `type: optional "service_account_actor"`

          default: service_account_actor

        - `ip_address: string`

        - `service_account_id: string`

        - `user_agent: string`

      - `ScimDirectorySyncActor object`

        - `type: optional "scim_directory_sync_actor"`

          default: scim_directory_sync_actor

        - `directory_id: string`

        - `workos_event_id: string`

        - `idp_connection_type: optional string or null`

      - `FederatedIdentityActor object`

        A federated external workload authenticated via a verified OIDC token.

        Carries the verified issuer, subject, and audience claims from the
        presented JWT.

        - `type: optional "federated_identity_actor"`

          default: federated_identity_actor

        - `issuer: string`

        - `subject: string`

        - `audience: optional array of string`

        - `ip_address: optional string or null`

        - `user_agent: optional string or null`

      - `FederatedActor object`

        An external identity asserted by a trusted provider — a cloud-provider
        gateway or a customer-registered federation issuer — acting without an
        Anthropic-provisioned account or service account.

        - `type: optional "federated_actor"`

          default: federated_actor

        - `provider: Aws or Azure or Gcp or Oidc`

          - `Aws object`

            Asserting party: the AWS account the organization is bound to.

            - `type: optional "aws"`

              default: aws

            - `account_id: string`

            - `signed_principal: string`

              The AWS-signed ARN of the IAM principal that requested the token.

          - `Azure object`

            Asserting party: the Azure subscription the organization is bound to.

            - `type: optional "azure"`

              default: azure

            - `subscription_id: string`

          - `Gcp object`

            Asserting party: the GCP project the organization is bound to.

            - `type: optional "gcp"`

              default: gcp

            - `project_number: string`

          - `Oidc object`

            Asserting party: a customer-registered OIDC federation issuer.

            - `type: optional "oidc"`

              default: oidc

            - `issuer: optional string or null`

              The federation issuer's URL. Null when the presented credential failed verification.

        - `ip_address: optional string or null`

        - `subject: optional string or null`

          The provider's verified identifier for the caller; its form depends on the provider.

        - `user_agent: optional string or null`

      - `AttestedDeviceActor object`

        An attested mobile device authenticated via Apple App Attest.

        - `type: optional "attested_device_actor"`

          default: attested_device_actor

        - `external_client_id: string`

        - `kid_hash: string`

        - `ip_address: optional string or null`

        - `user_agent: optional string or null`

    - `url: string`

      Always empty: the endpoint's destination URL is not recorded. Use `webhook_endpoint_id` to identify the endpoint.

    - `webhook_endpoint_id: string`

      Tagged webhook endpoint ID, e.g. "wep_01HX...".

    - `id: optional string`

      Unique identifier for the activity e.g. 'activity_abcd1234'

    - `created_at: optional string`

      When this activity occurred.

      format: date-time

    - `organization_id: optional string or null`

      Organization ID this activity is associated with

    - `organization_uuid: optional string or null`

      Organization UUID where the activity occurred. Null when the activity is not tied to an organization (for example, login and logout events or calls to the Compliance API).

    - `workspace_id: optional string or null`

      Tagged ID of the workspace the endpoint belongs to, e.g. "wrkspc_01HX...". Omitted when no workspace was recorded, as for an organization webhook endpoint, which belongs to the organization rather than a workspace.

  - `PlatformWebhookEndpointDeleted object`

    A webhook endpoint was deleted.

    - `type: optional "platform_webhook_endpoint_deleted"`

      default: platform_webhook_endpoint_deleted

    - `actor: APIActor or UserActor or UnauthenticatedUserActor or 9 more`

      - `APIActor object`

        - `type: optional "api_actor"`

          default: api_actor

        - `api_key_id: string`

        - `ip_address: string`

        - `user_agent: string`

      - `UserActor object`

        - `type: optional "user_actor"`

          default: user_actor

        - `email_address: string`

          format: email

        - `ip_address: string`

        - `user_agent: string`

        - `user_id: string`

      - `UnauthenticatedUserActor object`

        - `type: optional "unauthenticated_user_actor"`

          default: unauthenticated_user_actor

        - `ip_address: string`

        - `user_agent: string`

        - `unauthenticated_email_address: optional string or null`

          format: email

      - `AnthropicActor object`

        - `type: optional "anthropic_actor"`

          default: anthropic_actor

        - `email_address: optional string or null`

          format: email

      - `SystemActor object`

        Automated background processing performed by Anthropic systems, acting
        without a user or customer credential.

        - `type: optional "system_actor"`

          default: system_actor

        - `service: optional string or null`

          Name of the automated process that performed the action, when known.

      - `AgentActor object`

        An agent acting under its own identity rather than a user's.

        - `type: optional "agent_actor"`

          default: agent_actor

        - `agent_id: string`

          The agent's ID, such as "cagt_01HX...".

      - `AdminAPIKeyActor object`

        - `type: optional "admin_api_key_actor"`

          default: admin_api_key_actor

        - `admin_api_key_id: string`

        - `ip_address: string`

        - `user_agent: string`

      - `ServiceAccountActor object`

        - `type: optional "service_account_actor"`

          default: service_account_actor

        - `ip_address: string`

        - `service_account_id: string`

        - `user_agent: string`

      - `ScimDirectorySyncActor object`

        - `type: optional "scim_directory_sync_actor"`

          default: scim_directory_sync_actor

        - `directory_id: string`

        - `workos_event_id: string`

        - `idp_connection_type: optional string or null`

      - `FederatedIdentityActor object`

        A federated external workload authenticated via a verified OIDC token.

        Carries the verified issuer, subject, and audience claims from the
        presented JWT.

        - `type: optional "federated_identity_actor"`

          default: federated_identity_actor

        - `issuer: string`

        - `subject: string`

        - `audience: optional array of string`

        - `ip_address: optional string or null`

        - `user_agent: optional string or null`

      - `FederatedActor object`

        An external identity asserted by a trusted provider — a cloud-provider
        gateway or a customer-registered federation issuer — acting without an
        Anthropic-provisioned account or service account.

        - `type: optional "federated_actor"`

          default: federated_actor

        - `provider: Aws or Azure or Gcp or Oidc`

          - `Aws object`

            Asserting party: the AWS account the organization is bound to.

            - `type: optional "aws"`

              default: aws

            - `account_id: string`

            - `signed_principal: string`

              The AWS-signed ARN of the IAM principal that requested the token.

          - `Azure object`

            Asserting party: the Azure subscription the organization is bound to.

            - `type: optional "azure"`

              default: azure

            - `subscription_id: string`

          - `Gcp object`

            Asserting party: the GCP project the organization is bound to.

            - `type: optional "gcp"`

              default: gcp

            - `project_number: string`

          - `Oidc object`

            Asserting party: a customer-registered OIDC federation issuer.

            - `type: optional "oidc"`

              default: oidc

            - `issuer: optional string or null`

              The federation issuer's URL. Null when the presented credential failed verification.

        - `ip_address: optional string or null`

        - `subject: optional string or null`

          The provider's verified identifier for the caller; its form depends on the provider.

        - `user_agent: optional string or null`

      - `AttestedDeviceActor object`

        An attested mobile device authenticated via Apple App Attest.

        - `type: optional "attested_device_actor"`

          default: attested_device_actor

        - `external_client_id: string`

        - `kid_hash: string`

        - `ip_address: optional string or null`

        - `user_agent: optional string or null`

    - `webhook_endpoint_id: string`

      Tagged webhook endpoint ID, e.g. "wep_01HX...".

    - `id: optional string`

      Unique identifier for the activity e.g. 'activity_abcd1234'

    - `created_at: optional string`

      When this activity occurred.

      format: date-time

    - `organization_id: optional string or null`

      Organization ID this activity is associated with

    - `organization_uuid: optional string or null`

      Organization UUID where the activity occurred. Null when the activity is not tied to an organization (for example, login and logout events or calls to the Compliance API).

    - `workspace_id: optional string or null`

      Tagged ID of the workspace the endpoint belongs to, e.g. "wrkspc_01HX...". Omitted when no workspace was recorded, as for an organization webhook endpoint, which belongs to the organization rather than a workspace.

  - `PlatformWebhookEndpointSecretUpdated object`

    A webhook endpoint's signing secret was rotated. The previous secret was invalidated immediately.

    - `type: optional "platform_webhook_endpoint_secret_updated"`

      default: platform_webhook_endpoint_secret_updated

    - `actor: APIActor or UserActor or UnauthenticatedUserActor or 9 more`

      - `APIActor object`

        - `type: optional "api_actor"`

          default: api_actor

        - `api_key_id: string`

        - `ip_address: string`

        - `user_agent: string`

      - `UserActor object`

        - `type: optional "user_actor"`

          default: user_actor

        - `email_address: string`

          format: email

        - `ip_address: string`

        - `user_agent: string`

        - `user_id: string`

      - `UnauthenticatedUserActor object`

        - `type: optional "unauthenticated_user_actor"`

          default: unauthenticated_user_actor

        - `ip_address: string`

        - `user_agent: string`

        - `unauthenticated_email_address: optional string or null`

          format: email

      - `AnthropicActor object`

        - `type: optional "anthropic_actor"`

          default: anthropic_actor

        - `email_address: optional string or null`

          format: email

      - `SystemActor object`

        Automated background processing performed by Anthropic systems, acting
        without a user or customer credential.

        - `type: optional "system_actor"`

          default: system_actor

        - `service: optional string or null`

          Name of the automated process that performed the action, when known.

      - `AgentActor object`

        An agent acting under its own identity rather than a user's.

        - `type: optional "agent_actor"`

          default: agent_actor

        - `agent_id: string`

          The agent's ID, such as "cagt_01HX...".

      - `AdminAPIKeyActor object`

        - `type: optional "admin_api_key_actor"`

          default: admin_api_key_actor

        - `admin_api_key_id: string`

        - `ip_address: string`

        - `user_agent: string`

      - `ServiceAccountActor object`

        - `type: optional "service_account_actor"`

          default: service_account_actor

        - `ip_address: string`

        - `service_account_id: string`

        - `user_agent: string`

      - `ScimDirectorySyncActor object`

        - `type: optional "scim_directory_sync_actor"`

          default: scim_directory_sync_actor

        - `directory_id: string`

        - `workos_event_id: string`

        - `idp_connection_type: optional string or null`

      - `FederatedIdentityActor object`

        A federated external workload authenticated via a verified OIDC token.

        Carries the verified issuer, subject, and audience claims from the
        presented JWT.

        - `type: optional "federated_identity_actor"`

          default: federated_identity_actor

        - `issuer: string`

        - `subject: string`

        - `audience: optional array of string`

        - `ip_address: optional string or null`

        - `user_agent: optional string or null`

      - `FederatedActor object`

        An external identity asserted by a trusted provider — a cloud-provider
        gateway or a customer-registered federation issuer — acting without an
        Anthropic-provisioned account or service account.

        - `type: optional "federated_actor"`

          default: federated_actor

        - `provider: Aws or Azure or Gcp or Oidc`

          - `Aws object`

            Asserting party: the AWS account the organization is bound to.

            - `type: optional "aws"`

              default: aws

            - `account_id: string`

            - `signed_principal: string`

              The AWS-signed ARN of the IAM principal that requested the token.

          - `Azure object`

            Asserting party: the Azure subscription the organization is bound to.

            - `type: optional "azure"`

              default: azure

            - `subscription_id: string`

          - `Gcp object`

            Asserting party: the GCP project the organization is bound to.

            - `type: optional "gcp"`

              default: gcp

            - `project_number: string`

          - `Oidc object`

            Asserting party: a customer-registered OIDC federation issuer.

            - `type: optional "oidc"`

              default: oidc

            - `issuer: optional string or null`

              The federation issuer's URL. Null when the presented credential failed verification.

        - `ip_address: optional string or null`

        - `subject: optional string or null`

          The provider's verified identifier for the caller; its form depends on the provider.

        - `user_agent: optional string or null`

      - `AttestedDeviceActor object`

        An attested mobile device authenticated via Apple App Attest.

        - `type: optional "attested_device_actor"`

          default: attested_device_actor

        - `external_client_id: string`

        - `kid_hash: string`

        - `ip_address: optional string or null`

        - `user_agent: optional string or null`

    - `webhook_endpoint_id: string`

      Tagged webhook endpoint ID, e.g. "wep_01HX...".

    - `id: optional string`

      Unique identifier for the activity e.g. 'activity_abcd1234'

    - `created_at: optional string`

      When this activity occurred.

      format: date-time

    - `organization_id: optional string or null`

      Organization ID this activity is associated with

    - `organization_uuid: optional string or null`

      Organization UUID where the activity occurred. Null when the activity is not tied to an organization (for example, login and logout events or calls to the Compliance API).

    - `workspace_id: optional string or null`

      Tagged ID of the workspace the endpoint belongs to, e.g. "wrkspc_01HX...". Omitted when no workspace was recorded, as for an organization webhook endpoint, which belongs to the organization rather than a workspace.

  - `PlatformWebhookEndpointUpdated object`

    A webhook endpoint's configuration was updated.

    - `type: optional "platform_webhook_endpoint_updated"`

      default: platform_webhook_endpoint_updated

    - `actor: APIActor or UserActor or UnauthenticatedUserActor or 9 more`

      - `APIActor object`

        - `type: optional "api_actor"`

          default: api_actor

        - `api_key_id: string`

        - `ip_address: string`

        - `user_agent: string`

      - `UserActor object`

        - `type: optional "user_actor"`

          default: user_actor

        - `email_address: string`

          format: email

        - `ip_address: string`

        - `user_agent: string`

        - `user_id: string`

      - `UnauthenticatedUserActor object`

        - `type: optional "unauthenticated_user_actor"`

          default: unauthenticated_user_actor

        - `ip_address: string`

        - `user_agent: string`

        - `unauthenticated_email_address: optional string or null`

          format: email

      - `AnthropicActor object`

        - `type: optional "anthropic_actor"`

          default: anthropic_actor

        - `email_address: optional string or null`

          format: email

      - `SystemActor object`

        Automated background processing performed by Anthropic systems, acting
        without a user or customer credential.

        - `type: optional "system_actor"`

          default: system_actor

        - `service: optional string or null`

          Name of the automated process that performed the action, when known.

      - `AgentActor object`

        An agent acting under its own identity rather than a user's.

        - `type: optional "agent_actor"`

          default: agent_actor

        - `agent_id: string`

          The agent's ID, such as "cagt_01HX...".

      - `AdminAPIKeyActor object`

        - `type: optional "admin_api_key_actor"`

          default: admin_api_key_actor

        - `admin_api_key_id: string`

        - `ip_address: string`

        - `user_agent: string`

      - `ServiceAccountActor object`

        - `type: optional "service_account_actor"`

          default: service_account_actor

        - `ip_address: string`

        - `service_account_id: string`

        - `user_agent: string`

      - `ScimDirectorySyncActor object`

        - `type: optional "scim_directory_sync_actor"`

          default: scim_directory_sync_actor

        - `directory_id: string`

        - `workos_event_id: string`

        - `idp_connection_type: optional string or null`

      - `FederatedIdentityActor object`

        A federated external workload authenticated via a verified OIDC token.

        Carries the verified issuer, subject, and audience claims from the
        presented JWT.

        - `type: optional "federated_identity_actor"`

          default: federated_identity_actor

        - `issuer: string`

        - `subject: string`

        - `audience: optional array of string`

        - `ip_address: optional string or null`

        - `user_agent: optional string or null`

      - `FederatedActor object`

        An external identity asserted by a trusted provider — a cloud-provider
        gateway or a customer-registered federation issuer — acting without an
        Anthropic-provisioned account or service account.

        - `type: optional "federated_actor"`

          default: federated_actor

        - `provider: Aws or Azure or Gcp or Oidc`

          - `Aws object`

            Asserting party: the AWS account the organization is bound to.

            - `type: optional "aws"`

              default: aws

            - `account_id: string`

            - `signed_principal: string`

              The AWS-signed ARN of the IAM principal that requested the token.

          - `Azure object`

            Asserting party: the Azure subscription the organization is bound to.

            - `type: optional "azure"`

              default: azure

            - `subscription_id: string`

          - `Gcp object`

            Asserting party: the GCP project the organization is bound to.

            - `type: optional "gcp"`

              default: gcp

            - `project_number: string`

          - `Oidc object`

            Asserting party: a customer-registered OIDC federation issuer.

            - `type: optional "oidc"`

              default: oidc

            - `issuer: optional string or null`

              The federation issuer's URL. Null when the presented credential failed verification.

        - `ip_address: optional string or null`

        - `subject: optional string or null`

          The provider's verified identifier for the caller; its form depends on the provider.

        - `user_agent: optional string or null`

      - `AttestedDeviceActor object`

        An attested mobile device authenticated via Apple App Attest.

        - `type: optional "attested_device_actor"`

          default: attested_device_actor

        - `external_client_id: string`

        - `kid_hash: string`

        - `ip_address: optional string or null`

        - `user_agent: optional string or null`

    - `webhook_endpoint_id: string`

      Tagged webhook endpoint ID, e.g. "wep_01HX...".

    - `id: optional string`

      Unique identifier for the activity e.g. 'activity_abcd1234'

    - `created_at: optional string`

      When this activity occurred.

      format: date-time

    - `organization_id: optional string or null`

      Organization ID this activity is associated with

    - `organization_uuid: optional string or null`

      Organization UUID where the activity occurred. Null when the activity is not tied to an organization (for example, login and logout events or calls to the Compliance API).

    - `workspace_id: optional string or null`

      Tagged ID of the workspace the endpoint belongs to, e.g. "wrkspc_01HX...". Omitted when no workspace was recorded, as for an organization webhook endpoint, which belongs to the organization rather than a workspace.

  - `PlatformWorkspaceAnthropicHumanReviewUpdated object`

    The Anthropic human review setting of a workspace was enabled or disabled.

    - `type: optional "platform_workspace_anthropic_human_review_updated"`

      default: platform_workspace_anthropic_human_review_updated

    - `actor: APIActor or UserActor or UnauthenticatedUserActor or 9 more`

      - `APIActor object`

        - `type: optional "api_actor"`

          default: api_actor

        - `api_key_id: string`

        - `ip_address: string`

        - `user_agent: string`

      - `UserActor object`

        - `type: optional "user_actor"`

          default: user_actor

        - `email_address: string`

          format: email

        - `ip_address: string`

        - `user_agent: string`

        - `user_id: string`

      - `UnauthenticatedUserActor object`

        - `type: optional "unauthenticated_user_actor"`

          default: unauthenticated_user_actor

        - `ip_address: string`

        - `user_agent: string`

        - `unauthenticated_email_address: optional string or null`

          format: email

      - `AnthropicActor object`

        - `type: optional "anthropic_actor"`

          default: anthropic_actor

        - `email_address: optional string or null`

          format: email

      - `SystemActor object`

        Automated background processing performed by Anthropic systems, acting
        without a user or customer credential.

        - `type: optional "system_actor"`

          default: system_actor

        - `service: optional string or null`

          Name of the automated process that performed the action, when known.

      - `AgentActor object`

        An agent acting under its own identity rather than a user's.

        - `type: optional "agent_actor"`

          default: agent_actor

        - `agent_id: string`

          The agent's ID, such as "cagt_01HX...".

      - `AdminAPIKeyActor object`

        - `type: optional "admin_api_key_actor"`

          default: admin_api_key_actor

        - `admin_api_key_id: string`

        - `ip_address: string`

        - `user_agent: string`

      - `ServiceAccountActor object`

        - `type: optional "service_account_actor"`

          default: service_account_actor

        - `ip_address: string`

        - `service_account_id: string`

        - `user_agent: string`

      - `ScimDirectorySyncActor object`

        - `type: optional "scim_directory_sync_actor"`

          default: scim_directory_sync_actor

        - `directory_id: string`

        - `workos_event_id: string`

        - `idp_connection_type: optional string or null`

      - `FederatedIdentityActor object`

        A federated external workload authenticated via a verified OIDC token.

        Carries the verified issuer, subject, and audience claims from the
        presented JWT.

        - `type: optional "federated_identity_actor"`

          default: federated_identity_actor

        - `issuer: string`

        - `subject: string`

        - `audience: optional array of string`

        - `ip_address: optional string or null`

        - `user_agent: optional string or null`

      - `FederatedActor object`

        An external identity asserted by a trusted provider — a cloud-provider
        gateway or a customer-registered federation issuer — acting without an
        Anthropic-provisioned account or service account.

        - `type: optional "federated_actor"`

          default: federated_actor

        - `provider: Aws or Azure or Gcp or Oidc`

          - `Aws object`

            Asserting party: the AWS account the organization is bound to.

            - `type: optional "aws"`

              default: aws

            - `account_id: string`

            - `signed_principal: string`

              The AWS-signed ARN of the IAM principal that requested the token.

          - `Azure object`

            Asserting party: the Azure subscription the organization is bound to.

            - `type: optional "azure"`

              default: azure

            - `subscription_id: string`

          - `Gcp object`

            Asserting party: the GCP project the organization is bound to.

            - `type: optional "gcp"`

              default: gcp

            - `project_number: string`

          - `Oidc object`

            Asserting party: a customer-registered OIDC federation issuer.

            - `type: optional "oidc"`

              default: oidc

            - `issuer: optional string or null`

              The federation issuer's URL. Null when the presented credential failed verification.

        - `ip_address: optional string or null`

        - `subject: optional string or null`

          The provider's verified identifier for the caller; its form depends on the provider.

        - `user_agent: optional string or null`

      - `AttestedDeviceActor object`

        An attested mobile device authenticated via Apple App Attest.

        - `type: optional "attested_device_actor"`

          default: attested_device_actor

        - `external_client_id: string`

        - `kid_hash: string`

        - `ip_address: optional string or null`

        - `user_agent: optional string or null`

    - `workspace_id: string`

      Tagged ID of the workspace

    - `id: optional string`

      Unique identifier for the activity e.g. 'activity_abcd1234'

    - `created_at: optional string`

      When this activity occurred.

      format: date-time

    - `current_value: optional boolean or null`

      Whether the workspace's Anthropic human review setting is enabled immediately after this change

    - `organization_id: optional string or null`

      Organization ID this activity is associated with

    - `organization_uuid: optional string or null`

      Organization UUID where the activity occurred. Null when the activity is not tied to an organization (for example, login and logout events or calls to the Compliance API).

    - `previous_value: optional boolean or null`

      Whether the workspace's Anthropic human review setting was enabled immediately before this change

  - `PlatformWorkspaceArchived object`

    A workspace was archived.

    - `type: optional "platform_workspace_archived"`

      default: platform_workspace_archived

    - `actor: APIActor or UserActor or UnauthenticatedUserActor or 9 more`

      - `APIActor object`

        - `type: optional "api_actor"`

          default: api_actor

        - `api_key_id: string`

        - `ip_address: string`

        - `user_agent: string`

      - `UserActor object`

        - `type: optional "user_actor"`

          default: user_actor

        - `email_address: string`

          format: email

        - `ip_address: string`

        - `user_agent: string`

        - `user_id: string`

      - `UnauthenticatedUserActor object`

        - `type: optional "unauthenticated_user_actor"`

          default: unauthenticated_user_actor

        - `ip_address: string`

        - `user_agent: string`

        - `unauthenticated_email_address: optional string or null`

          format: email

      - `AnthropicActor object`

        - `type: optional "anthropic_actor"`

          default: anthropic_actor

        - `email_address: optional string or null`

          format: email

      - `SystemActor object`

        Automated background processing performed by Anthropic systems, acting
        without a user or customer credential.

        - `type: optional "system_actor"`

          default: system_actor

        - `service: optional string or null`

          Name of the automated process that performed the action, when known.

      - `AgentActor object`

        An agent acting under its own identity rather than a user's.

        - `type: optional "agent_actor"`

          default: agent_actor

        - `agent_id: string`

          The agent's ID, such as "cagt_01HX...".

      - `AdminAPIKeyActor object`

        - `type: optional "admin_api_key_actor"`

          default: admin_api_key_actor

        - `admin_api_key_id: string`

        - `ip_address: string`

        - `user_agent: string`

      - `ServiceAccountActor object`

        - `type: optional "service_account_actor"`

          default: service_account_actor

        - `ip_address: string`

        - `service_account_id: string`

        - `user_agent: string`

      - `ScimDirectorySyncActor object`

        - `type: optional "scim_directory_sync_actor"`

          default: scim_directory_sync_actor

        - `directory_id: string`

        - `workos_event_id: string`

        - `idp_connection_type: optional string or null`

      - `FederatedIdentityActor object`

        A federated external workload authenticated via a verified OIDC token.

        Carries the verified issuer, subject, and audience claims from the
        presented JWT.

        - `type: optional "federated_identity_actor"`

          default: federated_identity_actor

        - `issuer: string`

        - `subject: string`

        - `audience: optional array of string`

        - `ip_address: optional string or null`

        - `user_agent: optional string or null`

      - `FederatedActor object`

        An external identity asserted by a trusted provider — a cloud-provider
        gateway or a customer-registered federation issuer — acting without an
        Anthropic-provisioned account or service account.

        - `type: optional "federated_actor"`

          default: federated_actor

        - `provider: Aws or Azure or Gcp or Oidc`

          - `Aws object`

            Asserting party: the AWS account the organization is bound to.

            - `type: optional "aws"`

              default: aws

            - `account_id: string`

            - `signed_principal: string`

              The AWS-signed ARN of the IAM principal that requested the token.

          - `Azure object`

            Asserting party: the Azure subscription the organization is bound to.

            - `type: optional "azure"`

              default: azure

            - `subscription_id: string`

          - `Gcp object`

            Asserting party: the GCP project the organization is bound to.

            - `type: optional "gcp"`

              default: gcp

            - `project_number: string`

          - `Oidc object`

            Asserting party: a customer-registered OIDC federation issuer.

            - `type: optional "oidc"`

              default: oidc

            - `issuer: optional string or null`

              The federation issuer's URL. Null when the presented credential failed verification.

        - `ip_address: optional string or null`

        - `subject: optional string or null`

          The provider's verified identifier for the caller; its form depends on the provider.

        - `user_agent: optional string or null`

      - `AttestedDeviceActor object`

        An attested mobile device authenticated via Apple App Attest.

        - `type: optional "attested_device_actor"`

          default: attested_device_actor

        - `external_client_id: string`

        - `kid_hash: string`

        - `ip_address: optional string or null`

        - `user_agent: optional string or null`

    - `workspace_id: string`

      Tagged ID of the archived workspace

    - `id: optional string`

      Unique identifier for the activity e.g. 'activity_abcd1234'

    - `created_at: optional string`

      When this activity occurred.

      format: date-time

    - `organization_id: optional string or null`

      Organization ID this activity is associated with

    - `organization_uuid: optional string or null`

      Organization UUID where the activity occurred. Null when the activity is not tied to an organization (for example, login and logout events or calls to the Compliance API).

  - `PlatformWorkspaceCreated object`

    A workspace was created.

    - `type: optional "platform_workspace_created"`

      default: platform_workspace_created

    - `actor: APIActor or UserActor or UnauthenticatedUserActor or 9 more`

      - `APIActor object`

        - `type: optional "api_actor"`

          default: api_actor

        - `api_key_id: string`

        - `ip_address: string`

        - `user_agent: string`

      - `UserActor object`

        - `type: optional "user_actor"`

          default: user_actor

        - `email_address: string`

          format: email

        - `ip_address: string`

        - `user_agent: string`

        - `user_id: string`

      - `UnauthenticatedUserActor object`

        - `type: optional "unauthenticated_user_actor"`

          default: unauthenticated_user_actor

        - `ip_address: string`

        - `user_agent: string`

        - `unauthenticated_email_address: optional string or null`

          format: email

      - `AnthropicActor object`

        - `type: optional "anthropic_actor"`

          default: anthropic_actor

        - `email_address: optional string or null`

          format: email

      - `SystemActor object`

        Automated background processing performed by Anthropic systems, acting
        without a user or customer credential.

        - `type: optional "system_actor"`

          default: system_actor

        - `service: optional string or null`

          Name of the automated process that performed the action, when known.

      - `AgentActor object`

        An agent acting under its own identity rather than a user's.

        - `type: optional "agent_actor"`

          default: agent_actor

        - `agent_id: string`

          The agent's ID, such as "cagt_01HX...".

      - `AdminAPIKeyActor object`

        - `type: optional "admin_api_key_actor"`

          default: admin_api_key_actor

        - `admin_api_key_id: string`

        - `ip_address: string`

        - `user_agent: string`

      - `ServiceAccountActor object`

        - `type: optional "service_account_actor"`

          default: service_account_actor

        - `ip_address: string`

        - `service_account_id: string`

        - `user_agent: string`

      - `ScimDirectorySyncActor object`

        - `type: optional "scim_directory_sync_actor"`

          default: scim_directory_sync_actor

        - `directory_id: string`

        - `workos_event_id: string`

        - `idp_connection_type: optional string or null`

      - `FederatedIdentityActor object`

        A federated external workload authenticated via a verified OIDC token.

        Carries the verified issuer, subject, and audience claims from the
        presented JWT.

        - `type: optional "federated_identity_actor"`

          default: federated_identity_actor

        - `issuer: string`

        - `subject: string`

        - `audience: optional array of string`

        - `ip_address: optional string or null`

        - `user_agent: optional string or null`

      - `FederatedActor object`

        An external identity asserted by a trusted provider — a cloud-provider
        gateway or a customer-registered federation issuer — acting without an
        Anthropic-provisioned account or service account.

        - `type: optional "federated_actor"`

          default: federated_actor

        - `provider: Aws or Azure or Gcp or Oidc`

          - `Aws object`

            Asserting party: the AWS account the organization is bound to.

            - `type: optional "aws"`

              default: aws

            - `account_id: string`

            - `signed_principal: string`

              The AWS-signed ARN of the IAM principal that requested the token.

          - `Azure object`

            Asserting party: the Azure subscription the organization is bound to.

            - `type: optional "azure"`

              default: azure

            - `subscription_id: string`

          - `Gcp object`

            Asserting party: the GCP project the organization is bound to.

            - `type: optional "gcp"`

              default: gcp

            - `project_number: string`

          - `Oidc object`

            Asserting party: a customer-registered OIDC federation issuer.

            - `type: optional "oidc"`

              default: oidc

            - `issuer: optional string or null`

              The federation issuer's URL. Null when the presented credential failed verification.

        - `ip_address: optional string or null`

        - `subject: optional string or null`

          The provider's verified identifier for the caller; its form depends on the provider.

        - `user_agent: optional string or null`

      - `AttestedDeviceActor object`

        An attested mobile device authenticated via Apple App Attest.

        - `type: optional "attested_device_actor"`

          default: attested_device_actor

        - `external_client_id: string`

        - `kid_hash: string`

        - `ip_address: optional string or null`

        - `user_agent: optional string or null`

    - `workspace_id: string`

      Tagged ID of the created workspace

    - `id: optional string`

      Unique identifier for the activity e.g. 'activity_abcd1234'

    - `allowed_inference_geos: optional string or null`

      Inference geos the workspace allows, as a comma-separated list such as "global,us", or "unrestricted" when every geo is allowed

    - `created_at: optional string`

      When this activity occurred.

      format: date-time

    - `default_inference_geo: optional string or null`

      Inference geo the workspace uses when a request does not specify one

    - `display_color: optional string or null`

      Display color of the workspace, as a hex code such as "#ACA1CC"

    - `external_key_id: optional string or null`

      Tagged ID of the customer-managed encryption key the workspace uses; absent when it has none

    - `name: optional string or null`

      Name of the workspace

    - `organization_id: optional string or null`

      Organization ID this activity is associated with

    - `organization_uuid: optional string or null`

      Organization UUID where the activity occurred. Null when the activity is not tied to an organization (for example, login and logout events or calls to the Compliance API).

    - `source: optional "claude_code_sign_in" or "unspecified" or null`

      `claude_code_sign_in` when the workspace was created automatically because the actor signed in to Claude Code; absent otherwise

      - `"claude_code_sign_in"`

      - `"unspecified"`

    - `tag_count: optional number or null`

      Number of tags the workspace was created with; tag keys and values are never recorded

  - `PlatformWorkspaceExternalStorageAttached object`

    External Storage was attached to a workspace. Once the attach takes effect, the prompts and completions Anthropic retains from the workspace go to the storage's bucket.

    - `type: optional "platform_workspace_external_storage_attached"`

      default: platform_workspace_external_storage_attached

    - `actor: APIActor or UserActor or UnauthenticatedUserActor or 9 more`

      - `APIActor object`

        - `type: optional "api_actor"`

          default: api_actor

        - `api_key_id: string`

        - `ip_address: string`

        - `user_agent: string`

      - `UserActor object`

        - `type: optional "user_actor"`

          default: user_actor

        - `email_address: string`

          format: email

        - `ip_address: string`

        - `user_agent: string`

        - `user_id: string`

      - `UnauthenticatedUserActor object`

        - `type: optional "unauthenticated_user_actor"`

          default: unauthenticated_user_actor

        - `ip_address: string`

        - `user_agent: string`

        - `unauthenticated_email_address: optional string or null`

          format: email

      - `AnthropicActor object`

        - `type: optional "anthropic_actor"`

          default: anthropic_actor

        - `email_address: optional string or null`

          format: email

      - `SystemActor object`

        Automated background processing performed by Anthropic systems, acting
        without a user or customer credential.

        - `type: optional "system_actor"`

          default: system_actor

        - `service: optional string or null`

          Name of the automated process that performed the action, when known.

      - `AgentActor object`

        An agent acting under its own identity rather than a user's.

        - `type: optional "agent_actor"`

          default: agent_actor

        - `agent_id: string`

          The agent's ID, such as "cagt_01HX...".

      - `AdminAPIKeyActor object`

        - `type: optional "admin_api_key_actor"`

          default: admin_api_key_actor

        - `admin_api_key_id: string`

        - `ip_address: string`

        - `user_agent: string`

      - `ServiceAccountActor object`

        - `type: optional "service_account_actor"`

          default: service_account_actor

        - `ip_address: string`

        - `service_account_id: string`

        - `user_agent: string`

      - `ScimDirectorySyncActor object`

        - `type: optional "scim_directory_sync_actor"`

          default: scim_directory_sync_actor

        - `directory_id: string`

        - `workos_event_id: string`

        - `idp_connection_type: optional string or null`

      - `FederatedIdentityActor object`

        A federated external workload authenticated via a verified OIDC token.

        Carries the verified issuer, subject, and audience claims from the
        presented JWT.

        - `type: optional "federated_identity_actor"`

          default: federated_identity_actor

        - `issuer: string`

        - `subject: string`

        - `audience: optional array of string`

        - `ip_address: optional string or null`

        - `user_agent: optional string or null`

      - `FederatedActor object`

        An external identity asserted by a trusted provider — a cloud-provider
        gateway or a customer-registered federation issuer — acting without an
        Anthropic-provisioned account or service account.

        - `type: optional "federated_actor"`

          default: federated_actor

        - `provider: Aws or Azure or Gcp or Oidc`

          - `Aws object`

            Asserting party: the AWS account the organization is bound to.

            - `type: optional "aws"`

              default: aws

            - `account_id: string`

            - `signed_principal: string`

              The AWS-signed ARN of the IAM principal that requested the token.

          - `Azure object`

            Asserting party: the Azure subscription the organization is bound to.

            - `type: optional "azure"`

              default: azure

            - `subscription_id: string`

          - `Gcp object`

            Asserting party: the GCP project the organization is bound to.

            - `type: optional "gcp"`

              default: gcp

            - `project_number: string`

          - `Oidc object`

            Asserting party: a customer-registered OIDC federation issuer.

            - `type: optional "oidc"`

              default: oidc

            - `issuer: optional string or null`

              The federation issuer's URL. Null when the presented credential failed verification.

        - `ip_address: optional string or null`

        - `subject: optional string or null`

          The provider's verified identifier for the caller; its form depends on the provider.

        - `user_agent: optional string or null`

      - `AttestedDeviceActor object`

        An attested mobile device authenticated via Apple App Attest.

        - `type: optional "attested_device_actor"`

          default: attested_device_actor

        - `external_client_id: string`

        - `kid_hash: string`

        - `ip_address: optional string or null`

        - `user_agent: optional string or null`

    - `external_storage_id: string`

      Tagged ID of the attached External Storage

    - `workspace_id: string`

      Tagged ID of the workspace

    - `id: optional string`

      Unique identifier for the activity e.g. 'activity_abcd1234'

    - `created_at: optional string`

      When this activity occurred.

      format: date-time

    - `organization_id: optional string or null`

      Organization ID this activity is associated with

    - `organization_uuid: optional string or null`

      Organization UUID where the activity occurred. Null when the activity is not tied to an organization (for example, login and logout events or calls to the Compliance API).

  - `PlatformWorkspaceExternalStorageDetached object`

    External Storage was detached from a workspace, by an update that cleared or changed the workspace's storage, or by archiving the workspace.

    - `type: optional "platform_workspace_external_storage_detached"`

      default: platform_workspace_external_storage_detached

    - `actor: APIActor or UserActor or UnauthenticatedUserActor or 9 more`

      - `APIActor object`

        - `type: optional "api_actor"`

          default: api_actor

        - `api_key_id: string`

        - `ip_address: string`

        - `user_agent: string`

      - `UserActor object`

        - `type: optional "user_actor"`

          default: user_actor

        - `email_address: string`

          format: email

        - `ip_address: string`

        - `user_agent: string`

        - `user_id: string`

      - `UnauthenticatedUserActor object`

        - `type: optional "unauthenticated_user_actor"`

          default: unauthenticated_user_actor

        - `ip_address: string`

        - `user_agent: string`

        - `unauthenticated_email_address: optional string or null`

          format: email

      - `AnthropicActor object`

        - `type: optional "anthropic_actor"`

          default: anthropic_actor

        - `email_address: optional string or null`

          format: email

      - `SystemActor object`

        Automated background processing performed by Anthropic systems, acting
        without a user or customer credential.

        - `type: optional "system_actor"`

          default: system_actor

        - `service: optional string or null`

          Name of the automated process that performed the action, when known.

      - `AgentActor object`

        An agent acting under its own identity rather than a user's.

        - `type: optional "agent_actor"`

          default: agent_actor

        - `agent_id: string`

          The agent's ID, such as "cagt_01HX...".

      - `AdminAPIKeyActor object`

        - `type: optional "admin_api_key_actor"`

          default: admin_api_key_actor

        - `admin_api_key_id: string`

        - `ip_address: string`

        - `user_agent: string`

      - `ServiceAccountActor object`

        - `type: optional "service_account_actor"`

          default: service_account_actor

        - `ip_address: string`

        - `service_account_id: string`

        - `user_agent: string`

      - `ScimDirectorySyncActor object`

        - `type: optional "scim_directory_sync_actor"`

          default: scim_directory_sync_actor

        - `directory_id: string`

        - `workos_event_id: string`

        - `idp_connection_type: optional string or null`

      - `FederatedIdentityActor object`

        A federated external workload authenticated via a verified OIDC token.

        Carries the verified issuer, subject, and audience claims from the
        presented JWT.

        - `type: optional "federated_identity_actor"`

          default: federated_identity_actor

        - `issuer: string`

        - `subject: string`

        - `audience: optional array of string`

        - `ip_address: optional string or null`

        - `user_agent: optional string or null`

      - `FederatedActor object`

        An external identity asserted by a trusted provider — a cloud-provider
        gateway or a customer-registered federation issuer — acting without an
        Anthropic-provisioned account or service account.

        - `type: optional "federated_actor"`

          default: federated_actor

        - `provider: Aws or Azure or Gcp or Oidc`

          - `Aws object`

            Asserting party: the AWS account the organization is bound to.

            - `type: optional "aws"`

              default: aws

            - `account_id: string`

            - `signed_principal: string`

              The AWS-signed ARN of the IAM principal that requested the token.

          - `Azure object`

            Asserting party: the Azure subscription the organization is bound to.

            - `type: optional "azure"`

              default: azure

            - `subscription_id: string`

          - `Gcp object`

            Asserting party: the GCP project the organization is bound to.

            - `type: optional "gcp"`

              default: gcp

            - `project_number: string`

          - `Oidc object`

            Asserting party: a customer-registered OIDC federation issuer.

            - `type: optional "oidc"`

              default: oidc

            - `issuer: optional string or null`

              The federation issuer's URL. Null when the presented credential failed verification.

        - `ip_address: optional string or null`

        - `subject: optional string or null`

          The provider's verified identifier for the caller; its form depends on the provider.

        - `user_agent: optional string or null`

      - `AttestedDeviceActor object`

        An attested mobile device authenticated via Apple App Attest.

        - `type: optional "attested_device_actor"`

          default: attested_device_actor

        - `external_client_id: string`

        - `kid_hash: string`

        - `ip_address: optional string or null`

        - `user_agent: optional string or null`

    - `external_storage_id: string`

      Tagged ID of the detached External Storage

    - `workspace_id: string`

      Tagged ID of the workspace

    - `id: optional string`

      Unique identifier for the activity e.g. 'activity_abcd1234'

    - `created_at: optional string`

      When this activity occurred.

      format: date-time

    - `organization_id: optional string or null`

      Organization ID this activity is associated with

    - `organization_uuid: optional string or null`

      Organization UUID where the activity occurred. Null when the activity is not tied to an organization (for example, login and logout events or calls to the Compliance API).

  - `PlatformWorkspaceInferenceDataRetentionDisabled object`

    The zero data retention override was disabled for a workspace.

    - `type: optional "platform_workspace_inference_data_retention_disabled"`

      default: platform_workspace_inference_data_retention_disabled

    - `actor: APIActor or UserActor or UnauthenticatedUserActor or 9 more`

      - `APIActor object`

        - `type: optional "api_actor"`

          default: api_actor

        - `api_key_id: string`

        - `ip_address: string`

        - `user_agent: string`

      - `UserActor object`

        - `type: optional "user_actor"`

          default: user_actor

        - `email_address: string`

          format: email

        - `ip_address: string`

        - `user_agent: string`

        - `user_id: string`

      - `UnauthenticatedUserActor object`

        - `type: optional "unauthenticated_user_actor"`

          default: unauthenticated_user_actor

        - `ip_address: string`

        - `user_agent: string`

        - `unauthenticated_email_address: optional string or null`

          format: email

      - `AnthropicActor object`

        - `type: optional "anthropic_actor"`

          default: anthropic_actor

        - `email_address: optional string or null`

          format: email

      - `SystemActor object`

        Automated background processing performed by Anthropic systems, acting
        without a user or customer credential.

        - `type: optional "system_actor"`

          default: system_actor

        - `service: optional string or null`

          Name of the automated process that performed the action, when known.

      - `AgentActor object`

        An agent acting under its own identity rather than a user's.

        - `type: optional "agent_actor"`

          default: agent_actor

        - `agent_id: string`

          The agent's ID, such as "cagt_01HX...".

      - `AdminAPIKeyActor object`

        - `type: optional "admin_api_key_actor"`

          default: admin_api_key_actor

        - `admin_api_key_id: string`

        - `ip_address: string`

        - `user_agent: string`

      - `ServiceAccountActor object`

        - `type: optional "service_account_actor"`

          default: service_account_actor

        - `ip_address: string`

        - `service_account_id: string`

        - `user_agent: string`

      - `ScimDirectorySyncActor object`

        - `type: optional "scim_directory_sync_actor"`

          default: scim_directory_sync_actor

        - `directory_id: string`

        - `workos_event_id: string`

        - `idp_connection_type: optional string or null`

      - `FederatedIdentityActor object`

        A federated external workload authenticated via a verified OIDC token.

        Carries the verified issuer, subject, and audience claims from the
        presented JWT.

        - `type: optional "federated_identity_actor"`

          default: federated_identity_actor

        - `issuer: string`

        - `subject: string`

        - `audience: optional array of string`

        - `ip_address: optional string or null`

        - `user_agent: optional string or null`

      - `FederatedActor object`

        An external identity asserted by a trusted provider — a cloud-provider
        gateway or a customer-registered federation issuer — acting without an
        Anthropic-provisioned account or service account.

        - `type: optional "federated_actor"`

          default: federated_actor

        - `provider: Aws or Azure or Gcp or Oidc`

          - `Aws object`

            Asserting party: the AWS account the organization is bound to.

            - `type: optional "aws"`

              default: aws

            - `account_id: string`

            - `signed_principal: string`

              The AWS-signed ARN of the IAM principal that requested the token.

          - `Azure object`

            Asserting party: the Azure subscription the organization is bound to.

            - `type: optional "azure"`

              default: azure

            - `subscription_id: string`

          - `Gcp object`

            Asserting party: the GCP project the organization is bound to.

            - `type: optional "gcp"`

              default: gcp

            - `project_number: string`

          - `Oidc object`

            Asserting party: a customer-registered OIDC federation issuer.

            - `type: optional "oidc"`

              default: oidc

            - `issuer: optional string or null`

              The federation issuer's URL. Null when the presented credential failed verification.

        - `ip_address: optional string or null`

        - `subject: optional string or null`

          The provider's verified identifier for the caller; its form depends on the provider.

        - `user_agent: optional string or null`

      - `AttestedDeviceActor object`

        An attested mobile device authenticated via Apple App Attest.

        - `type: optional "attested_device_actor"`

          default: attested_device_actor

        - `external_client_id: string`

        - `kid_hash: string`

        - `ip_address: optional string or null`

        - `user_agent: optional string or null`

    - `workspace_id: string`

      Tagged ID of the workspace

    - `id: optional string`

      Unique identifier for the activity e.g. 'activity_abcd1234'

    - `created_at: optional string`

      When this activity occurred.

      format: date-time

    - `organization_id: optional string or null`

      Organization ID this activity is associated with

    - `organization_uuid: optional string or null`

      Organization UUID where the activity occurred. Null when the activity is not tied to an organization (for example, login and logout events or calls to the Compliance API).

    - `previous_value: optional boolean or null`

      Override state immediately before this change

  - `PlatformWorkspaceInferenceDataRetentionEnabled object`

    The zero data retention override was enabled for a workspace.

    - `type: optional "platform_workspace_inference_data_retention_enabled"`

      default: platform_workspace_inference_data_retention_enabled

    - `actor: APIActor or UserActor or UnauthenticatedUserActor or 9 more`

      - `APIActor object`

        - `type: optional "api_actor"`

          default: api_actor

        - `api_key_id: string`

        - `ip_address: string`

        - `user_agent: string`

      - `UserActor object`

        - `type: optional "user_actor"`

          default: user_actor

        - `email_address: string`

          format: email

        - `ip_address: string`

        - `user_agent: string`

        - `user_id: string`

      - `UnauthenticatedUserActor object`

        - `type: optional "unauthenticated_user_actor"`

          default: unauthenticated_user_actor

        - `ip_address: string`

        - `user_agent: string`

        - `unauthenticated_email_address: optional string or null`

          format: email

      - `AnthropicActor object`

        - `type: optional "anthropic_actor"`

          default: anthropic_actor

        - `email_address: optional string or null`

          format: email

      - `SystemActor object`

        Automated background processing performed by Anthropic systems, acting
        without a user or customer credential.

        - `type: optional "system_actor"`

          default: system_actor

        - `service: optional string or null`

          Name of the automated process that performed the action, when known.

      - `AgentActor object`

        An agent acting under its own identity rather than a user's.

        - `type: optional "agent_actor"`

          default: agent_actor

        - `agent_id: string`

          The agent's ID, such as "cagt_01HX...".

      - `AdminAPIKeyActor object`

        - `type: optional "admin_api_key_actor"`

          default: admin_api_key_actor

        - `admin_api_key_id: string`

        - `ip_address: string`

        - `user_agent: string`

      - `ServiceAccountActor object`

        - `type: optional "service_account_actor"`

          default: service_account_actor

        - `ip_address: string`

        - `service_account_id: string`

        - `user_agent: string`

      - `ScimDirectorySyncActor object`

        - `type: optional "scim_directory_sync_actor"`

          default: scim_directory_sync_actor

        - `directory_id: string`

        - `workos_event_id: string`

        - `idp_connection_type: optional string or null`

      - `FederatedIdentityActor object`

        A federated external workload authenticated via a verified OIDC token.

        Carries the verified issuer, subject, and audience claims from the
        presented JWT.

        - `type: optional "federated_identity_actor"`

          default: federated_identity_actor

        - `issuer: string`

        - `subject: string`

        - `audience: optional array of string`

        - `ip_address: optional string or null`

        - `user_agent: optional string or null`

      - `FederatedActor object`

        An external identity asserted by a trusted provider — a cloud-provider
        gateway or a customer-registered federation issuer — acting without an
        Anthropic-provisioned account or service account.

        - `type: optional "federated_actor"`

          default: federated_actor

        - `provider: Aws or Azure or Gcp or Oidc`

          - `Aws object`

            Asserting party: the AWS account the organization is bound to.

            - `type: optional "aws"`

              default: aws

            - `account_id: string`

            - `signed_principal: string`

              The AWS-signed ARN of the IAM principal that requested the token.

          - `Azure object`

            Asserting party: the Azure subscription the organization is bound to.

            - `type: optional "azure"`

              default: azure

            - `subscription_id: string`

          - `Gcp object`

            Asserting party: the GCP project the organization is bound to.

            - `type: optional "gcp"`

              default: gcp

            - `project_number: string`

          - `Oidc object`

            Asserting party: a customer-registered OIDC federation issuer.

            - `type: optional "oidc"`

              default: oidc

            - `issuer: optional string or null`

              The federation issuer's URL. Null when the presented credential failed verification.

        - `ip_address: optional string or null`

        - `subject: optional string or null`

          The provider's verified identifier for the caller; its form depends on the provider.

        - `user_agent: optional string or null`

      - `AttestedDeviceActor object`

        An attested mobile device authenticated via Apple App Attest.

        - `type: optional "attested_device_actor"`

          default: attested_device_actor

        - `external_client_id: string`

        - `kid_hash: string`

        - `ip_address: optional string or null`

        - `user_agent: optional string or null`

    - `workspace_id: string`

      Tagged ID of the workspace

    - `id: optional string`

      Unique identifier for the activity e.g. 'activity_abcd1234'

    - `created_at: optional string`

      When this activity occurred.

      format: date-time

    - `organization_id: optional string or null`

      Organization ID this activity is associated with

    - `organization_uuid: optional string or null`

      Organization UUID where the activity occurred. Null when the activity is not tied to an organization (for example, login and logout events or calls to the Compliance API).

    - `previous_value: optional boolean or null`

      Override state immediately before this change

  - `PlatformWorkspaceMemberAdded object`

    A member was added to a workspace.

    - `type: optional "platform_workspace_member_added"`

      default: platform_workspace_member_added

    - `actor: APIActor or UserActor or UnauthenticatedUserActor or 9 more`

      - `APIActor object`

        - `type: optional "api_actor"`

          default: api_actor

        - `api_key_id: string`

        - `ip_address: string`

        - `user_agent: string`

      - `UserActor object`

        - `type: optional "user_actor"`

          default: user_actor

        - `email_address: string`

          format: email

        - `ip_address: string`

        - `user_agent: string`

        - `user_id: string`

      - `UnauthenticatedUserActor object`

        - `type: optional "unauthenticated_user_actor"`

          default: unauthenticated_user_actor

        - `ip_address: string`

        - `user_agent: string`

        - `unauthenticated_email_address: optional string or null`

          format: email

      - `AnthropicActor object`

        - `type: optional "anthropic_actor"`

          default: anthropic_actor

        - `email_address: optional string or null`

          format: email

      - `SystemActor object`

        Automated background processing performed by Anthropic systems, acting
        without a user or customer credential.

        - `type: optional "system_actor"`

          default: system_actor

        - `service: optional string or null`

          Name of the automated process that performed the action, when known.

      - `AgentActor object`

        An agent acting under its own identity rather than a user's.

        - `type: optional "agent_actor"`

          default: agent_actor

        - `agent_id: string`

          The agent's ID, such as "cagt_01HX...".

      - `AdminAPIKeyActor object`

        - `type: optional "admin_api_key_actor"`

          default: admin_api_key_actor

        - `admin_api_key_id: string`

        - `ip_address: string`

        - `user_agent: string`

      - `ServiceAccountActor object`

        - `type: optional "service_account_actor"`

          default: service_account_actor

        - `ip_address: string`

        - `service_account_id: string`

        - `user_agent: string`

      - `ScimDirectorySyncActor object`

        - `type: optional "scim_directory_sync_actor"`

          default: scim_directory_sync_actor

        - `directory_id: string`

        - `workos_event_id: string`

        - `idp_connection_type: optional string or null`

      - `FederatedIdentityActor object`

        A federated external workload authenticated via a verified OIDC token.

        Carries the verified issuer, subject, and audience claims from the
        presented JWT.

        - `type: optional "federated_identity_actor"`

          default: federated_identity_actor

        - `issuer: string`

        - `subject: string`

        - `audience: optional array of string`

        - `ip_address: optional string or null`

        - `user_agent: optional string or null`

      - `FederatedActor object`

        An external identity asserted by a trusted provider — a cloud-provider
        gateway or a customer-registered federation issuer — acting without an
        Anthropic-provisioned account or service account.

        - `type: optional "federated_actor"`

          default: federated_actor

        - `provider: Aws or Azure or Gcp or Oidc`

          - `Aws object`

            Asserting party: the AWS account the organization is bound to.

            - `type: optional "aws"`

              default: aws

            - `account_id: string`

            - `signed_principal: string`

              The AWS-signed ARN of the IAM principal that requested the token.

          - `Azure object`

            Asserting party: the Azure subscription the organization is bound to.

            - `type: optional "azure"`

              default: azure

            - `subscription_id: string`

          - `Gcp object`

            Asserting party: the GCP project the organization is bound to.

            - `type: optional "gcp"`

              default: gcp

            - `project_number: string`

          - `Oidc object`

            Asserting party: a customer-registered OIDC federation issuer.

            - `type: optional "oidc"`

              default: oidc

            - `issuer: optional string or null`

              The federation issuer's URL. Null when the presented credential failed verification.

        - `ip_address: optional string or null`

        - `subject: optional string or null`

          The provider's verified identifier for the caller; its form depends on the provider.

        - `user_agent: optional string or null`

      - `AttestedDeviceActor object`

        An attested mobile device authenticated via Apple App Attest.

        - `type: optional "attested_device_actor"`

          default: attested_device_actor

        - `external_client_id: string`

        - `kid_hash: string`

        - `ip_address: optional string or null`

        - `user_agent: optional string or null`

    - `user_id: string`

      Tagged ID of the added member

    - `workspace_id: string`

      Tagged ID of the workspace

    - `id: optional string`

      Unique identifier for the activity e.g. 'activity_abcd1234'

    - `created_at: optional string`

      When this activity occurred.

      format: date-time

    - `organization_id: optional string or null`

      Organization ID this activity is associated with

    - `organization_uuid: optional string or null`

      Organization UUID where the activity occurred. Null when the activity is not tied to an organization (for example, login and logout events or calls to the Compliance API).

    - `source: optional "claude_code_sign_in" or "unspecified" or null`

      `claude_code_sign_in` when the member was added automatically because they signed in to Claude Code; absent otherwise

      - `"claude_code_sign_in"`

      - `"unspecified"`

  - `PlatformWorkspaceMemberRemoved object`

    A member was removed from a workspace.

    - `type: optional "platform_workspace_member_removed"`

      default: platform_workspace_member_removed

    - `actor: APIActor or UserActor or UnauthenticatedUserActor or 9 more`

      - `APIActor object`

        - `type: optional "api_actor"`

          default: api_actor

        - `api_key_id: string`

        - `ip_address: string`

        - `user_agent: string`

      - `UserActor object`

        - `type: optional "user_actor"`

          default: user_actor

        - `email_address: string`

          format: email

        - `ip_address: string`

        - `user_agent: string`

        - `user_id: string`

      - `UnauthenticatedUserActor object`

        - `type: optional "unauthenticated_user_actor"`

          default: unauthenticated_user_actor

        - `ip_address: string`

        - `user_agent: string`

        - `unauthenticated_email_address: optional string or null`

          format: email

      - `AnthropicActor object`

        - `type: optional "anthropic_actor"`

          default: anthropic_actor

        - `email_address: optional string or null`

          format: email

      - `SystemActor object`

        Automated background processing performed by Anthropic systems, acting
        without a user or customer credential.

        - `type: optional "system_actor"`

          default: system_actor

        - `service: optional string or null`

          Name of the automated process that performed the action, when known.

      - `AgentActor object`

        An agent acting under its own identity rather than a user's.

        - `type: optional "agent_actor"`

          default: agent_actor

        - `agent_id: string`

          The agent's ID, such as "cagt_01HX...".

      - `AdminAPIKeyActor object`

        - `type: optional "admin_api_key_actor"`

          default: admin_api_key_actor

        - `admin_api_key_id: string`

        - `ip_address: string`

        - `user_agent: string`

      - `ServiceAccountActor object`

        - `type: optional "service_account_actor"`

          default: service_account_actor

        - `ip_address: string`

        - `service_account_id: string`

        - `user_agent: string`

      - `ScimDirectorySyncActor object`

        - `type: optional "scim_directory_sync_actor"`

          default: scim_directory_sync_actor

        - `directory_id: string`

        - `workos_event_id: string`

        - `idp_connection_type: optional string or null`

      - `FederatedIdentityActor object`

        A federated external workload authenticated via a verified OIDC token.

        Carries the verified issuer, subject, and audience claims from the
        presented JWT.

        - `type: optional "federated_identity_actor"`

          default: federated_identity_actor

        - `issuer: string`

        - `subject: string`

        - `audience: optional array of string`

        - `ip_address: optional string or null`

        - `user_agent: optional string or null`

      - `FederatedActor object`

        An external identity asserted by a trusted provider — a cloud-provider
        gateway or a customer-registered federation issuer — acting without an
        Anthropic-provisioned account or service account.

        - `type: optional "federated_actor"`

          default: federated_actor

        - `provider: Aws or Azure or Gcp or Oidc`

          - `Aws object`

            Asserting party: the AWS account the organization is bound to.

            - `type: optional "aws"`

              default: aws

            - `account_id: string`

            - `signed_principal: string`

              The AWS-signed ARN of the IAM principal that requested the token.

          - `Azure object`

            Asserting party: the Azure subscription the organization is bound to.

            - `type: optional "azure"`

              default: azure

            - `subscription_id: string`

          - `Gcp object`

            Asserting party: the GCP project the organization is bound to.

            - `type: optional "gcp"`

              default: gcp

            - `project_number: string`

          - `Oidc object`

            Asserting party: a customer-registered OIDC federation issuer.

            - `type: optional "oidc"`

              default: oidc

            - `issuer: optional string or null`

              The federation issuer's URL. Null when the presented credential failed verification.

        - `ip_address: optional string or null`

        - `subject: optional string or null`

          The provider's verified identifier for the caller; its form depends on the provider.

        - `user_agent: optional string or null`

      - `AttestedDeviceActor object`

        An attested mobile device authenticated via Apple App Attest.

        - `type: optional "attested_device_actor"`

          default: attested_device_actor

        - `external_client_id: string`

        - `kid_hash: string`

        - `ip_address: optional string or null`

        - `user_agent: optional string or null`

    - `user_id: string`

      Tagged ID of the removed member

    - `workspace_id: string`

      Tagged ID of the workspace

    - `id: optional string`

      Unique identifier for the activity e.g. 'activity_abcd1234'

    - `created_at: optional string`

      When this activity occurred.

      format: date-time

    - `organization_id: optional string or null`

      Organization ID this activity is associated with

    - `organization_uuid: optional string or null`

      Organization UUID where the activity occurred. Null when the activity is not tied to an organization (for example, login and logout events or calls to the Compliance API).

  - `PlatformWorkspaceMemberUpdated object`

    A workspace member was updated.

    - `type: optional "platform_workspace_member_updated"`

      default: platform_workspace_member_updated

    - `actor: APIActor or UserActor or UnauthenticatedUserActor or 9 more`

      - `APIActor object`

        - `type: optional "api_actor"`

          default: api_actor

        - `api_key_id: string`

        - `ip_address: string`

        - `user_agent: string`

      - `UserActor object`

        - `type: optional "user_actor"`

          default: user_actor

        - `email_address: string`

          format: email

        - `ip_address: string`

        - `user_agent: string`

        - `user_id: string`

      - `UnauthenticatedUserActor object`

        - `type: optional "unauthenticated_user_actor"`

          default: unauthenticated_user_actor

        - `ip_address: string`

        - `user_agent: string`

        - `unauthenticated_email_address: optional string or null`

          format: email

      - `AnthropicActor object`

        - `type: optional "anthropic_actor"`

          default: anthropic_actor

        - `email_address: optional string or null`

          format: email

      - `SystemActor object`

        Automated background processing performed by Anthropic systems, acting
        without a user or customer credential.

        - `type: optional "system_actor"`

          default: system_actor

        - `service: optional string or null`

          Name of the automated process that performed the action, when known.

      - `AgentActor object`

        An agent acting under its own identity rather than a user's.

        - `type: optional "agent_actor"`

          default: agent_actor

        - `agent_id: string`

          The agent's ID, such as "cagt_01HX...".

      - `AdminAPIKeyActor object`

        - `type: optional "admin_api_key_actor"`

          default: admin_api_key_actor

        - `admin_api_key_id: string`

        - `ip_address: string`

        - `user_agent: string`

      - `ServiceAccountActor object`

        - `type: optional "service_account_actor"`

          default: service_account_actor

        - `ip_address: string`

        - `service_account_id: string`

        - `user_agent: string`

      - `ScimDirectorySyncActor object`

        - `type: optional "scim_directory_sync_actor"`

          default: scim_directory_sync_actor

        - `directory_id: string`

        - `workos_event_id: string`

        - `idp_connection_type: optional string or null`

      - `FederatedIdentityActor object`

        A federated external workload authenticated via a verified OIDC token.

        Carries the verified issuer, subject, and audience claims from the
        presented JWT.

        - `type: optional "federated_identity_actor"`

          default: federated_identity_actor

        - `issuer: string`

        - `subject: string`

        - `audience: optional array of string`

        - `ip_address: optional string or null`

        - `user_agent: optional string or null`

      - `FederatedActor object`

        An external identity asserted by a trusted provider — a cloud-provider
        gateway or a customer-registered federation issuer — acting without an
        Anthropic-provisioned account or service account.

        - `type: optional "federated_actor"`

          default: federated_actor

        - `provider: Aws or Azure or Gcp or Oidc`

          - `Aws object`

            Asserting party: the AWS account the organization is bound to.

            - `type: optional "aws"`

              default: aws

            - `account_id: string`

            - `signed_principal: string`

              The AWS-signed ARN of the IAM principal that requested the token.

          - `Azure object`

            Asserting party: the Azure subscription the organization is bound to.

            - `type: optional "azure"`

              default: azure

            - `subscription_id: string`

          - `Gcp object`

            Asserting party: the GCP project the organization is bound to.

            - `type: optional "gcp"`

              default: gcp

            - `project_number: string`

          - `Oidc object`

            Asserting party: a customer-registered OIDC federation issuer.

            - `type: optional "oidc"`

              default: oidc

            - `issuer: optional string or null`

              The federation issuer's URL. Null when the presented credential failed verification.

        - `ip_address: optional string or null`

        - `subject: optional string or null`

          The provider's verified identifier for the caller; its form depends on the provider.

        - `user_agent: optional string or null`

      - `AttestedDeviceActor object`

        An attested mobile device authenticated via Apple App Attest.

        - `type: optional "attested_device_actor"`

          default: attested_device_actor

        - `external_client_id: string`

        - `kid_hash: string`

        - `ip_address: optional string or null`

        - `user_agent: optional string or null`

    - `user_id: string`

      Tagged ID of the updated member

    - `workspace_id: string`

      Tagged ID of the workspace

    - `id: optional string`

      Unique identifier for the activity e.g. 'activity_abcd1234'

    - `created_at: optional string`

      When this activity occurred.

      format: date-time

    - `organization_id: optional string or null`

      Organization ID this activity is associated with

    - `organization_uuid: optional string or null`

      Organization UUID where the activity occurred. Null when the activity is not tied to an organization (for example, login and logout events or calls to the Compliance API).

    - `updates: optional array of object`

      The field-level changes applied in this update

      - `type: "unspecified" or "workspace_role"`

        The workspace member field that changed

        - `"unspecified"`

        - `"workspace_role"`

      - `current_value: string`

        Field value immediately after this change

      - `previous_value: string`

        Field value immediately before this change

  - `PlatformWorkspaceMemberViewed object`

    A workspace member was viewed.

    - `type: optional "platform_workspace_member_viewed"`

      default: platform_workspace_member_viewed

    - `actor: APIActor or UserActor or UnauthenticatedUserActor or 9 more`

      - `APIActor object`

        - `type: optional "api_actor"`

          default: api_actor

        - `api_key_id: string`

        - `ip_address: string`

        - `user_agent: string`

      - `UserActor object`

        - `type: optional "user_actor"`

          default: user_actor

        - `email_address: string`

          format: email

        - `ip_address: string`

        - `user_agent: string`

        - `user_id: string`

      - `UnauthenticatedUserActor object`

        - `type: optional "unauthenticated_user_actor"`

          default: unauthenticated_user_actor

        - `ip_address: string`

        - `user_agent: string`

        - `unauthenticated_email_address: optional string or null`

          format: email

      - `AnthropicActor object`

        - `type: optional "anthropic_actor"`

          default: anthropic_actor

        - `email_address: optional string or null`

          format: email

      - `SystemActor object`

        Automated background processing performed by Anthropic systems, acting
        without a user or customer credential.

        - `type: optional "system_actor"`

          default: system_actor

        - `service: optional string or null`

          Name of the automated process that performed the action, when known.

      - `AgentActor object`

        An agent acting under its own identity rather than a user's.

        - `type: optional "agent_actor"`

          default: agent_actor

        - `agent_id: string`

          The agent's ID, such as "cagt_01HX...".

      - `AdminAPIKeyActor object`

        - `type: optional "admin_api_key_actor"`

          default: admin_api_key_actor

        - `admin_api_key_id: string`

        - `ip_address: string`

        - `user_agent: string`

      - `ServiceAccountActor object`

        - `type: optional "service_account_actor"`

          default: service_account_actor

        - `ip_address: string`

        - `service_account_id: string`

        - `user_agent: string`

      - `ScimDirectorySyncActor object`

        - `type: optional "scim_directory_sync_actor"`

          default: scim_directory_sync_actor

        - `directory_id: string`

        - `workos_event_id: string`

        - `idp_connection_type: optional string or null`

      - `FederatedIdentityActor object`

        A federated external workload authenticated via a verified OIDC token.

        Carries the verified issuer, subject, and audience claims from the
        presented JWT.

        - `type: optional "federated_identity_actor"`

          default: federated_identity_actor

        - `issuer: string`

        - `subject: string`

        - `audience: optional array of string`

        - `ip_address: optional string or null`

        - `user_agent: optional string or null`

      - `FederatedActor object`

        An external identity asserted by a trusted provider — a cloud-provider
        gateway or a customer-registered federation issuer — acting without an
        Anthropic-provisioned account or service account.

        - `type: optional "federated_actor"`

          default: federated_actor

        - `provider: Aws or Azure or Gcp or Oidc`

          - `Aws object`

            Asserting party: the AWS account the organization is bound to.

            - `type: optional "aws"`

              default: aws

            - `account_id: string`

            - `signed_principal: string`

              The AWS-signed ARN of the IAM principal that requested the token.

          - `Azure object`

            Asserting party: the Azure subscription the organization is bound to.

            - `type: optional "azure"`

              default: azure

            - `subscription_id: string`

          - `Gcp object`

            Asserting party: the GCP project the organization is bound to.

            - `type: optional "gcp"`

              default: gcp

            - `project_number: string`

          - `Oidc object`

            Asserting party: a customer-registered OIDC federation issuer.

            - `type: optional "oidc"`

              default: oidc

            - `issuer: optional string or null`

              The federation issuer's URL. Null when the presented credential failed verification.

        - `ip_address: optional string or null`

        - `subject: optional string or null`

          The provider's verified identifier for the caller; its form depends on the provider.

        - `user_agent: optional string or null`

      - `AttestedDeviceActor object`

        An attested mobile device authenticated via Apple App Attest.

        - `type: optional "attested_device_actor"`

          default: attested_device_actor

        - `external_client_id: string`

        - `kid_hash: string`

        - `ip_address: optional string or null`

        - `user_agent: optional string or null`

    - `user_id: string`

      Tagged ID of the viewed member

    - `workspace_id: string`

      Tagged ID of the workspace

    - `id: optional string`

      Unique identifier for the activity e.g. 'activity_abcd1234'

    - `created_at: optional string`

      When this activity occurred.

      format: date-time

    - `organization_id: optional string or null`

      Organization ID this activity is associated with

    - `organization_uuid: optional string or null`

      Organization UUID where the activity occurred. Null when the activity is not tied to an organization (for example, login and logout events or calls to the Compliance API).

  - `PlatformWorkspaceMembersListed object`

    Workspace members were listed.

    - `type: optional "platform_workspace_members_listed"`

      default: platform_workspace_members_listed

    - `actor: APIActor or UserActor or UnauthenticatedUserActor or 9 more`

      - `APIActor object`

        - `type: optional "api_actor"`

          default: api_actor

        - `api_key_id: string`

        - `ip_address: string`

        - `user_agent: string`

      - `UserActor object`

        - `type: optional "user_actor"`

          default: user_actor

        - `email_address: string`

          format: email

        - `ip_address: string`

        - `user_agent: string`

        - `user_id: string`

      - `UnauthenticatedUserActor object`

        - `type: optional "unauthenticated_user_actor"`

          default: unauthenticated_user_actor

        - `ip_address: string`

        - `user_agent: string`

        - `unauthenticated_email_address: optional string or null`

          format: email

      - `AnthropicActor object`

        - `type: optional "anthropic_actor"`

          default: anthropic_actor

        - `email_address: optional string or null`

          format: email

      - `SystemActor object`

        Automated background processing performed by Anthropic systems, acting
        without a user or customer credential.

        - `type: optional "system_actor"`

          default: system_actor

        - `service: optional string or null`

          Name of the automated process that performed the action, when known.

      - `AgentActor object`

        An agent acting under its own identity rather than a user's.

        - `type: optional "agent_actor"`

          default: agent_actor

        - `agent_id: string`

          The agent's ID, such as "cagt_01HX...".

      - `AdminAPIKeyActor object`

        - `type: optional "admin_api_key_actor"`

          default: admin_api_key_actor

        - `admin_api_key_id: string`

        - `ip_address: string`

        - `user_agent: string`

      - `ServiceAccountActor object`

        - `type: optional "service_account_actor"`

          default: service_account_actor

        - `ip_address: string`

        - `service_account_id: string`

        - `user_agent: string`

      - `ScimDirectorySyncActor object`

        - `type: optional "scim_directory_sync_actor"`

          default: scim_directory_sync_actor

        - `directory_id: string`

        - `workos_event_id: string`

        - `idp_connection_type: optional string or null`

      - `FederatedIdentityActor object`

        A federated external workload authenticated via a verified OIDC token.

        Carries the verified issuer, subject, and audience claims from the
        presented JWT.

        - `type: optional "federated_identity_actor"`

          default: federated_identity_actor

        - `issuer: string`

        - `subject: string`

        - `audience: optional array of string`

        - `ip_address: optional string or null`

        - `user_agent: optional string or null`

      - `FederatedActor object`

        An external identity asserted by a trusted provider — a cloud-provider
        gateway or a customer-registered federation issuer — acting without an
        Anthropic-provisioned account or service account.

        - `type: optional "federated_actor"`

          default: federated_actor

        - `provider: Aws or Azure or Gcp or Oidc`

          - `Aws object`

            Asserting party: the AWS account the organization is bound to.

            - `type: optional "aws"`

              default: aws

            - `account_id: string`

            - `signed_principal: string`

              The AWS-signed ARN of the IAM principal that requested the token.

          - `Azure object`

            Asserting party: the Azure subscription the organization is bound to.

            - `type: optional "azure"`

              default: azure

            - `subscription_id: string`

          - `Gcp object`

            Asserting party: the GCP project the organization is bound to.

            - `type: optional "gcp"`

              default: gcp

            - `project_number: string`

          - `Oidc object`

            Asserting party: a customer-registered OIDC federation issuer.

            - `type: optional "oidc"`

              default: oidc

            - `issuer: optional string or null`

              The federation issuer's URL. Null when the presented credential failed verification.

        - `ip_address: optional string or null`

        - `subject: optional string or null`

          The provider's verified identifier for the caller; its form depends on the provider.

        - `user_agent: optional string or null`

      - `AttestedDeviceActor object`

        An attested mobile device authenticated via Apple App Attest.

        - `type: optional "attested_device_actor"`

          default: attested_device_actor

        - `external_client_id: string`

        - `kid_hash: string`

        - `ip_address: optional string or null`

        - `user_agent: optional string or null`

    - `workspace_id: string`

      Tagged ID of the workspace

    - `id: optional string`

      Unique identifier for the activity e.g. 'activity_abcd1234'

    - `created_at: optional string`

      When this activity occurred.

      format: date-time

    - `organization_id: optional string or null`

      Organization ID this activity is associated with

    - `organization_uuid: optional string or null`

      Organization UUID where the activity occurred. Null when the activity is not tied to an organization (for example, login and logout events or calls to the Compliance API).

  - `PlatformWorkspaceRateLimitDeleted object`

    A workspace rate limit was deleted.

    - `type: optional "platform_workspace_rate_limit_deleted"`

      default: platform_workspace_rate_limit_deleted

    - `actor: APIActor or UserActor or UnauthenticatedUserActor or 9 more`

      - `APIActor object`

        - `type: optional "api_actor"`

          default: api_actor

        - `api_key_id: string`

        - `ip_address: string`

        - `user_agent: string`

      - `UserActor object`

        - `type: optional "user_actor"`

          default: user_actor

        - `email_address: string`

          format: email

        - `ip_address: string`

        - `user_agent: string`

        - `user_id: string`

      - `UnauthenticatedUserActor object`

        - `type: optional "unauthenticated_user_actor"`

          default: unauthenticated_user_actor

        - `ip_address: string`

        - `user_agent: string`

        - `unauthenticated_email_address: optional string or null`

          format: email

      - `AnthropicActor object`

        - `type: optional "anthropic_actor"`

          default: anthropic_actor

        - `email_address: optional string or null`

          format: email

      - `SystemActor object`

        Automated background processing performed by Anthropic systems, acting
        without a user or customer credential.

        - `type: optional "system_actor"`

          default: system_actor

        - `service: optional string or null`

          Name of the automated process that performed the action, when known.

      - `AgentActor object`

        An agent acting under its own identity rather than a user's.

        - `type: optional "agent_actor"`

          default: agent_actor

        - `agent_id: string`

          The agent's ID, such as "cagt_01HX...".

      - `AdminAPIKeyActor object`

        - `type: optional "admin_api_key_actor"`

          default: admin_api_key_actor

        - `admin_api_key_id: string`

        - `ip_address: string`

        - `user_agent: string`

      - `ServiceAccountActor object`

        - `type: optional "service_account_actor"`

          default: service_account_actor

        - `ip_address: string`

        - `service_account_id: string`

        - `user_agent: string`

      - `ScimDirectorySyncActor object`

        - `type: optional "scim_directory_sync_actor"`

          default: scim_directory_sync_actor

        - `directory_id: string`

        - `workos_event_id: string`

        - `idp_connection_type: optional string or null`

      - `FederatedIdentityActor object`

        A federated external workload authenticated via a verified OIDC token.

        Carries the verified issuer, subject, and audience claims from the
        presented JWT.

        - `type: optional "federated_identity_actor"`

          default: federated_identity_actor

        - `issuer: string`

        - `subject: string`

        - `audience: optional array of string`

        - `ip_address: optional string or null`

        - `user_agent: optional string or null`

      - `FederatedActor object`

        An external identity asserted by a trusted provider — a cloud-provider
        gateway or a customer-registered federation issuer — acting without an
        Anthropic-provisioned account or service account.

        - `type: optional "federated_actor"`

          default: federated_actor

        - `provider: Aws or Azure or Gcp or Oidc`

          - `Aws object`

            Asserting party: the AWS account the organization is bound to.

            - `type: optional "aws"`

              default: aws

            - `account_id: string`

            - `signed_principal: string`

              The AWS-signed ARN of the IAM principal that requested the token.

          - `Azure object`

            Asserting party: the Azure subscription the organization is bound to.

            - `type: optional "azure"`

              default: azure

            - `subscription_id: string`

          - `Gcp object`

            Asserting party: the GCP project the organization is bound to.

            - `type: optional "gcp"`

              default: gcp

            - `project_number: string`

          - `Oidc object`

            Asserting party: a customer-registered OIDC federation issuer.

            - `type: optional "oidc"`

              default: oidc

            - `issuer: optional string or null`

              The federation issuer's URL. Null when the presented credential failed verification.

        - `ip_address: optional string or null`

        - `subject: optional string or null`

          The provider's verified identifier for the caller; its form depends on the provider.

        - `user_agent: optional string or null`

      - `AttestedDeviceActor object`

        An attested mobile device authenticated via Apple App Attest.

        - `type: optional "attested_device_actor"`

          default: attested_device_actor

        - `external_client_id: string`

        - `kid_hash: string`

        - `ip_address: optional string or null`

        - `user_agent: optional string or null`

    - `limiter_type: string`

      Type of rate limiter

    - `model_group: string`

      Model group the rate limit applied to

    - `workspace_id: string`

      Tagged ID of the workspace

    - `id: optional string`

      Unique identifier for the activity e.g. 'activity_abcd1234'

    - `created_at: optional string`

      When this activity occurred.

      format: date-time

    - `organization_id: optional string or null`

      Organization ID this activity is associated with

    - `organization_uuid: optional string or null`

      Organization UUID where the activity occurred. Null when the activity is not tied to an organization (for example, login and logout events or calls to the Compliance API).

  - `PlatformWorkspaceRateLimitUpdated object`

    A workspace rate limit was created or updated.

    - `type: optional "platform_workspace_rate_limit_updated"`

      default: platform_workspace_rate_limit_updated

    - `actor: APIActor or UserActor or UnauthenticatedUserActor or 9 more`

      - `APIActor object`

        - `type: optional "api_actor"`

          default: api_actor

        - `api_key_id: string`

        - `ip_address: string`

        - `user_agent: string`

      - `UserActor object`

        - `type: optional "user_actor"`

          default: user_actor

        - `email_address: string`

          format: email

        - `ip_address: string`

        - `user_agent: string`

        - `user_id: string`

      - `UnauthenticatedUserActor object`

        - `type: optional "unauthenticated_user_actor"`

          default: unauthenticated_user_actor

        - `ip_address: string`

        - `user_agent: string`

        - `unauthenticated_email_address: optional string or null`

          format: email

      - `AnthropicActor object`

        - `type: optional "anthropic_actor"`

          default: anthropic_actor

        - `email_address: optional string or null`

          format: email

      - `SystemActor object`

        Automated background processing performed by Anthropic systems, acting
        without a user or customer credential.

        - `type: optional "system_actor"`

          default: system_actor

        - `service: optional string or null`

          Name of the automated process that performed the action, when known.

      - `AgentActor object`

        An agent acting under its own identity rather than a user's.

        - `type: optional "agent_actor"`

          default: agent_actor

        - `agent_id: string`

          The agent's ID, such as "cagt_01HX...".

      - `AdminAPIKeyActor object`

        - `type: optional "admin_api_key_actor"`

          default: admin_api_key_actor

        - `admin_api_key_id: string`

        - `ip_address: string`

        - `user_agent: string`

      - `ServiceAccountActor object`

        - `type: optional "service_account_actor"`

          default: service_account_actor

        - `ip_address: string`

        - `service_account_id: string`

        - `user_agent: string`

      - `ScimDirectorySyncActor object`

        - `type: optional "scim_directory_sync_actor"`

          default: scim_directory_sync_actor

        - `directory_id: string`

        - `workos_event_id: string`

        - `idp_connection_type: optional string or null`

      - `FederatedIdentityActor object`

        A federated external workload authenticated via a verified OIDC token.

        Carries the verified issuer, subject, and audience claims from the
        presented JWT.

        - `type: optional "federated_identity_actor"`

          default: federated_identity_actor

        - `issuer: string`

        - `subject: string`

        - `audience: optional array of string`

        - `ip_address: optional string or null`

        - `user_agent: optional string or null`

      - `FederatedActor object`

        An external identity asserted by a trusted provider — a cloud-provider
        gateway or a customer-registered federation issuer — acting without an
        Anthropic-provisioned account or service account.

        - `type: optional "federated_actor"`

          default: federated_actor

        - `provider: Aws or Azure or Gcp or Oidc`

          - `Aws object`

            Asserting party: the AWS account the organization is bound to.

            - `type: optional "aws"`

              default: aws

            - `account_id: string`

            - `signed_principal: string`

              The AWS-signed ARN of the IAM principal that requested the token.

          - `Azure object`

            Asserting party: the Azure subscription the organization is bound to.

            - `type: optional "azure"`

              default: azure

            - `subscription_id: string`

          - `Gcp object`

            Asserting party: the GCP project the organization is bound to.

            - `type: optional "gcp"`

              default: gcp

            - `project_number: string`

          - `Oidc object`

            Asserting party: a customer-registered OIDC federation issuer.

            - `type: optional "oidc"`

              default: oidc

            - `issuer: optional string or null`

              The federation issuer's URL. Null when the presented credential failed verification.

        - `ip_address: optional string or null`

        - `subject: optional string or null`

          The provider's verified identifier for the caller; its form depends on the provider.

        - `user_agent: optional string or null`

      - `AttestedDeviceActor object`

        An attested mobile device authenticated via Apple App Attest.

        - `type: optional "attested_device_actor"`

          default: attested_device_actor

        - `external_client_id: string`

        - `kid_hash: string`

        - `ip_address: optional string or null`

        - `user_agent: optional string or null`

    - `limiter_type: string`

      Type of rate limiter

    - `model_group: string`

      Model group the rate limit applies to

    - `value: number`

      New rate limit value

    - `workspace_id: string`

      Tagged ID of the workspace

    - `id: optional string`

      Unique identifier for the activity e.g. 'activity_abcd1234'

    - `created_at: optional string`

      When this activity occurred.

      format: date-time

    - `organization_id: optional string or null`

      Organization ID this activity is associated with

    - `organization_uuid: optional string or null`

      Organization UUID where the activity occurred. Null when the activity is not tied to an organization (for example, login and logout events or calls to the Compliance API).

  - `PlatformWorkspaceUpdated object`

    A workspace was updated.

    - `type: optional "platform_workspace_updated"`

      default: platform_workspace_updated

    - `actor: APIActor or UserActor or UnauthenticatedUserActor or 9 more`

      - `APIActor object`

        - `type: optional "api_actor"`

          default: api_actor

        - `api_key_id: string`

        - `ip_address: string`

        - `user_agent: string`

      - `UserActor object`

        - `type: optional "user_actor"`

          default: user_actor

        - `email_address: string`

          format: email

        - `ip_address: string`

        - `user_agent: string`

        - `user_id: string`

      - `UnauthenticatedUserActor object`

        - `type: optional "unauthenticated_user_actor"`

          default: unauthenticated_user_actor

        - `ip_address: string`

        - `user_agent: string`

        - `unauthenticated_email_address: optional string or null`

          format: email

      - `AnthropicActor object`

        - `type: optional "anthropic_actor"`

          default: anthropic_actor

        - `email_address: optional string or null`

          format: email

      - `SystemActor object`

        Automated background processing performed by Anthropic systems, acting
        without a user or customer credential.

        - `type: optional "system_actor"`

          default: system_actor

        - `service: optional string or null`

          Name of the automated process that performed the action, when known.

      - `AgentActor object`

        An agent acting under its own identity rather than a user's.

        - `type: optional "agent_actor"`

          default: agent_actor

        - `agent_id: string`

          The agent's ID, such as "cagt_01HX...".

      - `AdminAPIKeyActor object`

        - `type: optional "admin_api_key_actor"`

          default: admin_api_key_actor

        - `admin_api_key_id: string`

        - `ip_address: string`

        - `user_agent: string`

      - `ServiceAccountActor object`

        - `type: optional "service_account_actor"`

          default: service_account_actor

        - `ip_address: string`

        - `service_account_id: string`

        - `user_agent: string`

      - `ScimDirectorySyncActor object`

        - `type: optional "scim_directory_sync_actor"`

          default: scim_directory_sync_actor

        - `directory_id: string`

        - `workos_event_id: string`

        - `idp_connection_type: optional string or null`

      - `FederatedIdentityActor object`

        A federated external workload authenticated via a verified OIDC token.

        Carries the verified issuer, subject, and audience claims from the
        presented JWT.

        - `type: optional "federated_identity_actor"`

          default: federated_identity_actor

        - `issuer: string`

        - `subject: string`

        - `audience: optional array of string`

        - `ip_address: optional string or null`

        - `user_agent: optional string or null`

      - `FederatedActor object`

        An external identity asserted by a trusted provider — a cloud-provider
        gateway or a customer-registered federation issuer — acting without an
        Anthropic-provisioned account or service account.

        - `type: optional "federated_actor"`

          default: federated_actor

        - `provider: Aws or Azure or Gcp or Oidc`

          - `Aws object`

            Asserting party: the AWS account the organization is bound to.

            - `type: optional "aws"`

              default: aws

            - `account_id: string`

            - `signed_principal: string`

              The AWS-signed ARN of the IAM principal that requested the token.

          - `Azure object`

            Asserting party: the Azure subscription the organization is bound to.

            - `type: optional "azure"`

              default: azure

            - `subscription_id: string`

          - `Gcp object`

            Asserting party: the GCP project the organization is bound to.

            - `type: optional "gcp"`

              default: gcp

            - `project_number: string`

          - `Oidc object`

            Asserting party: a customer-registered OIDC federation issuer.

            - `type: optional "oidc"`

              default: oidc

            - `issuer: optional string or null`

              The federation issuer's URL. Null when the presented credential failed verification.

        - `ip_address: optional string or null`

        - `subject: optional string or null`

          The provider's verified identifier for the caller; its form depends on the provider.

        - `user_agent: optional string or null`

      - `AttestedDeviceActor object`

        An attested mobile device authenticated via Apple App Attest.

        - `type: optional "attested_device_actor"`

          default: attested_device_actor

        - `external_client_id: string`

        - `kid_hash: string`

        - `ip_address: optional string or null`

        - `user_agent: optional string or null`

    - `workspace_id: string`

      Tagged ID of the updated workspace

    - `id: optional string`

      Unique identifier for the activity e.g. 'activity_abcd1234'

    - `created_at: optional string`

      When this activity occurred.

      format: date-time

    - `organization_id: optional string or null`

      Organization ID this activity is associated with

    - `organization_uuid: optional string or null`

      Organization UUID where the activity occurred. Null when the activity is not tied to an organization (for example, login and logout events or calls to the Compliance API).

    - `updates: optional array of object`

      The field-level changes applied in this update

      - `type: "allowed_inference_geos" or "default_inference_geo" or "display_color" or 9 more`

        The workspace field that changed. The types that start with `max_` are limits, and an empty value means that the workspace has no such limit.

        - `"allowed_inference_geos"`

        - `"default_inference_geo"`

        - `"display_color"`

        - `"external_key_config_id"`

        - `"inference_data_retention"`

        - `"max_api_key_age_hours"`

        - `"max_api_keys"`

        - `"max_members"`

        - `"max_oauth_apps"`

        - `"name"`

        - `"tag_count"`

        - `"unspecified"`

      - `current_value: string`

        Field value immediately after this change. For tag_count, the number of tags as a decimal string; tag keys and values are never recorded.

      - `previous_value: string`

        Field value immediately before this change. For tag_count, the number of tags as a decimal string; tag keys and values are never recorded.

  - `PlatformWorkspaceUserProfileAttached object`

    A user profile was attached to a workspace, so that inference requests served by the workspace must name that profile.

    - `type: optional "platform_workspace_user_profile_attached"`

      default: platform_workspace_user_profile_attached

    - `actor: APIActor or UserActor or UnauthenticatedUserActor or 9 more`

      - `APIActor object`

        - `type: optional "api_actor"`

          default: api_actor

        - `api_key_id: string`

        - `ip_address: string`

        - `user_agent: string`

      - `UserActor object`

        - `type: optional "user_actor"`

          default: user_actor

        - `email_address: string`

          format: email

        - `ip_address: string`

        - `user_agent: string`

        - `user_id: string`

      - `UnauthenticatedUserActor object`

        - `type: optional "unauthenticated_user_actor"`

          default: unauthenticated_user_actor

        - `ip_address: string`

        - `user_agent: string`

        - `unauthenticated_email_address: optional string or null`

          format: email

      - `AnthropicActor object`

        - `type: optional "anthropic_actor"`

          default: anthropic_actor

        - `email_address: optional string or null`

          format: email

      - `SystemActor object`

        Automated background processing performed by Anthropic systems, acting
        without a user or customer credential.

        - `type: optional "system_actor"`

          default: system_actor

        - `service: optional string or null`

          Name of the automated process that performed the action, when known.

      - `AgentActor object`

        An agent acting under its own identity rather than a user's.

        - `type: optional "agent_actor"`

          default: agent_actor

        - `agent_id: string`

          The agent's ID, such as "cagt_01HX...".

      - `AdminAPIKeyActor object`

        - `type: optional "admin_api_key_actor"`

          default: admin_api_key_actor

        - `admin_api_key_id: string`

        - `ip_address: string`

        - `user_agent: string`

      - `ServiceAccountActor object`

        - `type: optional "service_account_actor"`

          default: service_account_actor

        - `ip_address: string`

        - `service_account_id: string`

        - `user_agent: string`

      - `ScimDirectorySyncActor object`

        - `type: optional "scim_directory_sync_actor"`

          default: scim_directory_sync_actor

        - `directory_id: string`

        - `workos_event_id: string`

        - `idp_connection_type: optional string or null`

      - `FederatedIdentityActor object`

        A federated external workload authenticated via a verified OIDC token.

        Carries the verified issuer, subject, and audience claims from the
        presented JWT.

        - `type: optional "federated_identity_actor"`

          default: federated_identity_actor

        - `issuer: string`

        - `subject: string`

        - `audience: optional array of string`

        - `ip_address: optional string or null`

        - `user_agent: optional string or null`

      - `FederatedActor object`

        An external identity asserted by a trusted provider — a cloud-provider
        gateway or a customer-registered federation issuer — acting without an
        Anthropic-provisioned account or service account.

        - `type: optional "federated_actor"`

          default: federated_actor

        - `provider: Aws or Azure or Gcp or Oidc`

          - `Aws object`

            Asserting party: the AWS account the organization is bound to.

            - `type: optional "aws"`

              default: aws

            - `account_id: string`

            - `signed_principal: string`

              The AWS-signed ARN of the IAM principal that requested the token.

          - `Azure object`

            Asserting party: the Azure subscription the organization is bound to.

            - `type: optional "azure"`

              default: azure

            - `subscription_id: string`

          - `Gcp object`

            Asserting party: the GCP project the organization is bound to.

            - `type: optional "gcp"`

              default: gcp

            - `project_number: string`

          - `Oidc object`

            Asserting party: a customer-registered OIDC federation issuer.

            - `type: optional "oidc"`

              default: oidc

            - `issuer: optional string or null`

              The federation issuer's URL. Null when the presented credential failed verification.

        - `ip_address: optional string or null`

        - `subject: optional string or null`

          The provider's verified identifier for the caller; its form depends on the provider.

        - `user_agent: optional string or null`

      - `AttestedDeviceActor object`

        An attested mobile device authenticated via Apple App Attest.

        - `type: optional "attested_device_actor"`

          default: attested_device_actor

        - `external_client_id: string`

        - `kid_hash: string`

        - `ip_address: optional string or null`

        - `user_agent: optional string or null`

    - `user_profile_id: string`

      Tagged ID of the attached user profile

    - `workspace_id: string`

      Tagged ID of the workspace

    - `id: optional string`

      Unique identifier for the activity e.g. 'activity_abcd1234'

    - `created_at: optional string`

      When this activity occurred.

      format: date-time

    - `organization_id: optional string or null`

      Organization ID this activity is associated with

    - `organization_uuid: optional string or null`

      Organization UUID where the activity occurred. Null when the activity is not tied to an organization (for example, login and logout events or calls to the Compliance API).

  - `ClaudePluginCreated object`

    Plugin was created.

    - `type: optional "claude_plugin_created"`

      default: claude_plugin_created

    - `actor: APIActor or UserActor or UnauthenticatedUserActor or 9 more`

      - `APIActor object`

        - `type: optional "api_actor"`

          default: api_actor

        - `api_key_id: string`

        - `ip_address: string`

        - `user_agent: string`

      - `UserActor object`

        - `type: optional "user_actor"`

          default: user_actor

        - `email_address: string`

          format: email

        - `ip_address: string`

        - `user_agent: string`

        - `user_id: string`

      - `UnauthenticatedUserActor object`

        - `type: optional "unauthenticated_user_actor"`

          default: unauthenticated_user_actor

        - `ip_address: string`

        - `user_agent: string`

        - `unauthenticated_email_address: optional string or null`

          format: email

      - `AnthropicActor object`

        - `type: optional "anthropic_actor"`

          default: anthropic_actor

        - `email_address: optional string or null`

          format: email

      - `SystemActor object`

        Automated background processing performed by Anthropic systems, acting
        without a user or customer credential.

        - `type: optional "system_actor"`

          default: system_actor

        - `service: optional string or null`

          Name of the automated process that performed the action, when known.

      - `AgentActor object`

        An agent acting under its own identity rather than a user's.

        - `type: optional "agent_actor"`

          default: agent_actor

        - `agent_id: string`

          The agent's ID, such as "cagt_01HX...".

      - `AdminAPIKeyActor object`

        - `type: optional "admin_api_key_actor"`

          default: admin_api_key_actor

        - `admin_api_key_id: string`

        - `ip_address: string`

        - `user_agent: string`

      - `ServiceAccountActor object`

        - `type: optional "service_account_actor"`

          default: service_account_actor

        - `ip_address: string`

        - `service_account_id: string`

        - `user_agent: string`

      - `ScimDirectorySyncActor object`

        - `type: optional "scim_directory_sync_actor"`

          default: scim_directory_sync_actor

        - `directory_id: string`

        - `workos_event_id: string`

        - `idp_connection_type: optional string or null`

      - `FederatedIdentityActor object`

        A federated external workload authenticated via a verified OIDC token.

        Carries the verified issuer, subject, and audience claims from the
        presented JWT.

        - `type: optional "federated_identity_actor"`

          default: federated_identity_actor

        - `issuer: string`

        - `subject: string`

        - `audience: optional array of string`

        - `ip_address: optional string or null`

        - `user_agent: optional string or null`

      - `FederatedActor object`

        An external identity asserted by a trusted provider — a cloud-provider
        gateway or a customer-registered federation issuer — acting without an
        Anthropic-provisioned account or service account.

        - `type: optional "federated_actor"`

          default: federated_actor

        - `provider: Aws or Azure or Gcp or Oidc`

          - `Aws object`

            Asserting party: the AWS account the organization is bound to.

            - `type: optional "aws"`

              default: aws

            - `account_id: string`

            - `signed_principal: string`

              The AWS-signed ARN of the IAM principal that requested the token.

          - `Azure object`

            Asserting party: the Azure subscription the organization is bound to.

            - `type: optional "azure"`

              default: azure

            - `subscription_id: string`

          - `Gcp object`

            Asserting party: the GCP project the organization is bound to.

            - `type: optional "gcp"`

              default: gcp

            - `project_number: string`

          - `Oidc object`

            Asserting party: a customer-registered OIDC federation issuer.

            - `type: optional "oidc"`

              default: oidc

            - `issuer: optional string or null`

              The federation issuer's URL. Null when the presented credential failed verification.

        - `ip_address: optional string or null`

        - `subject: optional string or null`

          The provider's verified identifier for the caller; its form depends on the provider.

        - `user_agent: optional string or null`

      - `AttestedDeviceActor object`

        An attested mobile device authenticated via Apple App Attest.

        - `type: optional "attested_device_actor"`

          default: attested_device_actor

        - `external_client_id: string`

        - `kid_hash: string`

        - `ip_address: optional string or null`

        - `user_agent: optional string or null`

    - `id: optional string`

      Unique identifier for the activity e.g. 'activity_abcd1234'

    - `created_at: optional string`

      When this activity occurred.

      format: date-time

    - `organization_id: optional string or null`

      Organization ID this activity is associated with

    - `organization_uuid: optional string or null`

      Organization UUID where the activity occurred. Null when the activity is not tied to an organization (for example, login and logout events or calls to the Compliance API).

    - `plugin_id: optional string or null`

    - `plugin_name: optional string or null`

  - `ClaudePluginDeleted object`

    Plugin was deleted.

    - `type: optional "claude_plugin_deleted"`

      default: claude_plugin_deleted

    - `actor: APIActor or UserActor or UnauthenticatedUserActor or 9 more`

      - `APIActor object`

        - `type: optional "api_actor"`

          default: api_actor

        - `api_key_id: string`

        - `ip_address: string`

        - `user_agent: string`

      - `UserActor object`

        - `type: optional "user_actor"`

          default: user_actor

        - `email_address: string`

          format: email

        - `ip_address: string`

        - `user_agent: string`

        - `user_id: string`

      - `UnauthenticatedUserActor object`

        - `type: optional "unauthenticated_user_actor"`

          default: unauthenticated_user_actor

        - `ip_address: string`

        - `user_agent: string`

        - `unauthenticated_email_address: optional string or null`

          format: email

      - `AnthropicActor object`

        - `type: optional "anthropic_actor"`

          default: anthropic_actor

        - `email_address: optional string or null`

          format: email

      - `SystemActor object`

        Automated background processing performed by Anthropic systems, acting
        without a user or customer credential.

        - `type: optional "system_actor"`

          default: system_actor

        - `service: optional string or null`

          Name of the automated process that performed the action, when known.

      - `AgentActor object`

        An agent acting under its own identity rather than a user's.

        - `type: optional "agent_actor"`

          default: agent_actor

        - `agent_id: string`

          The agent's ID, such as "cagt_01HX...".

      - `AdminAPIKeyActor object`

        - `type: optional "admin_api_key_actor"`

          default: admin_api_key_actor

        - `admin_api_key_id: string`

        - `ip_address: string`

        - `user_agent: string`

      - `ServiceAccountActor object`

        - `type: optional "service_account_actor"`

          default: service_account_actor

        - `ip_address: string`

        - `service_account_id: string`

        - `user_agent: string`

      - `ScimDirectorySyncActor object`

        - `type: optional "scim_directory_sync_actor"`

          default: scim_directory_sync_actor

        - `directory_id: string`

        - `workos_event_id: string`

        - `idp_connection_type: optional string or null`

      - `FederatedIdentityActor object`

        A federated external workload authenticated via a verified OIDC token.

        Carries the verified issuer, subject, and audience claims from the
        presented JWT.

        - `type: optional "federated_identity_actor"`

          default: federated_identity_actor

        - `issuer: string`

        - `subject: string`

        - `audience: optional array of string`

        - `ip_address: optional string or null`

        - `user_agent: optional string or null`

      - `FederatedActor object`

        An external identity asserted by a trusted provider — a cloud-provider
        gateway or a customer-registered federation issuer — acting without an
        Anthropic-provisioned account or service account.

        - `type: optional "federated_actor"`

          default: federated_actor

        - `provider: Aws or Azure or Gcp or Oidc`

          - `Aws object`

            Asserting party: the AWS account the organization is bound to.

            - `type: optional "aws"`

              default: aws

            - `account_id: string`

            - `signed_principal: string`

              The AWS-signed ARN of the IAM principal that requested the token.

          - `Azure object`

            Asserting party: the Azure subscription the organization is bound to.

            - `type: optional "azure"`

              default: azure

            - `subscription_id: string`

          - `Gcp object`

            Asserting party: the GCP project the organization is bound to.

            - `type: optional "gcp"`

              default: gcp

            - `project_number: string`

          - `Oidc object`

            Asserting party: a customer-registered OIDC federation issuer.

            - `type: optional "oidc"`

              default: oidc

            - `issuer: optional string or null`

              The federation issuer's URL. Null when the presented credential failed verification.

        - `ip_address: optional string or null`

        - `subject: optional string or null`

          The provider's verified identifier for the caller; its form depends on the provider.

        - `user_agent: optional string or null`

      - `AttestedDeviceActor object`

        An attested mobile device authenticated via Apple App Attest.

        - `type: optional "attested_device_actor"`

          default: attested_device_actor

        - `external_client_id: string`

        - `kid_hash: string`

        - `ip_address: optional string or null`

        - `user_agent: optional string or null`

    - `id: optional string`

      Unique identifier for the activity e.g. 'activity_abcd1234'

    - `created_at: optional string`

      When this activity occurred.

      format: date-time

    - `organization_id: optional string or null`

      Organization ID this activity is associated with

    - `organization_uuid: optional string or null`

      Organization UUID where the activity occurred. Null when the activity is not tied to an organization (for example, login and logout events or calls to the Compliance API).

    - `plugin_id: optional string or null`

    - `plugin_name: optional string or null`

  - `ClaudePluginDisabled object`

    User disabled a plugin for their account.

    - `type: optional "claude_plugin_disabled"`

      default: claude_plugin_disabled

    - `actor: APIActor or UserActor or UnauthenticatedUserActor or 9 more`

      - `APIActor object`

        - `type: optional "api_actor"`

          default: api_actor

        - `api_key_id: string`

        - `ip_address: string`

        - `user_agent: string`

      - `UserActor object`

        - `type: optional "user_actor"`

          default: user_actor

        - `email_address: string`

          format: email

        - `ip_address: string`

        - `user_agent: string`

        - `user_id: string`

      - `UnauthenticatedUserActor object`

        - `type: optional "unauthenticated_user_actor"`

          default: unauthenticated_user_actor

        - `ip_address: string`

        - `user_agent: string`

        - `unauthenticated_email_address: optional string or null`

          format: email

      - `AnthropicActor object`

        - `type: optional "anthropic_actor"`

          default: anthropic_actor

        - `email_address: optional string or null`

          format: email

      - `SystemActor object`

        Automated background processing performed by Anthropic systems, acting
        without a user or customer credential.

        - `type: optional "system_actor"`

          default: system_actor

        - `service: optional string or null`

          Name of the automated process that performed the action, when known.

      - `AgentActor object`

        An agent acting under its own identity rather than a user's.

        - `type: optional "agent_actor"`

          default: agent_actor

        - `agent_id: string`

          The agent's ID, such as "cagt_01HX...".

      - `AdminAPIKeyActor object`

        - `type: optional "admin_api_key_actor"`

          default: admin_api_key_actor

        - `admin_api_key_id: string`

        - `ip_address: string`

        - `user_agent: string`

      - `ServiceAccountActor object`

        - `type: optional "service_account_actor"`

          default: service_account_actor

        - `ip_address: string`

        - `service_account_id: string`

        - `user_agent: string`

      - `ScimDirectorySyncActor object`

        - `type: optional "scim_directory_sync_actor"`

          default: scim_directory_sync_actor

        - `directory_id: string`

        - `workos_event_id: string`

        - `idp_connection_type: optional string or null`

      - `FederatedIdentityActor object`

        A federated external workload authenticated via a verified OIDC token.

        Carries the verified issuer, subject, and audience claims from the
        presented JWT.

        - `type: optional "federated_identity_actor"`

          default: federated_identity_actor

        - `issuer: string`

        - `subject: string`

        - `audience: optional array of string`

        - `ip_address: optional string or null`

        - `user_agent: optional string or null`

      - `FederatedActor object`

        An external identity asserted by a trusted provider — a cloud-provider
        gateway or a customer-registered federation issuer — acting without an
        Anthropic-provisioned account or service account.

        - `type: optional "federated_actor"`

          default: federated_actor

        - `provider: Aws or Azure or Gcp or Oidc`

          - `Aws object`

            Asserting party: the AWS account the organization is bound to.

            - `type: optional "aws"`

              default: aws

            - `account_id: string`

            - `signed_principal: string`

              The AWS-signed ARN of the IAM principal that requested the token.

          - `Azure object`

            Asserting party: the Azure subscription the organization is bound to.

            - `type: optional "azure"`

              default: azure

            - `subscription_id: string`

          - `Gcp object`

            Asserting party: the GCP project the organization is bound to.

            - `type: optional "gcp"`

              default: gcp

            - `project_number: string`

          - `Oidc object`

            Asserting party: a customer-registered OIDC federation issuer.

            - `type: optional "oidc"`

              default: oidc

            - `issuer: optional string or null`

              The federation issuer's URL. Null when the presented credential failed verification.

        - `ip_address: optional string or null`

        - `subject: optional string or null`

          The provider's verified identifier for the caller; its form depends on the provider.

        - `user_agent: optional string or null`

      - `AttestedDeviceActor object`

        An attested mobile device authenticated via Apple App Attest.

        - `type: optional "attested_device_actor"`

          default: attested_device_actor

        - `external_client_id: string`

        - `kid_hash: string`

        - `ip_address: optional string or null`

        - `user_agent: optional string or null`

    - `id: optional string`

      Unique identifier for the activity e.g. 'activity_abcd1234'

    - `created_at: optional string`

      When this activity occurred.

      format: date-time

    - `marketplace_id: optional string or null`

      Identifier of the marketplace the plugin was installed from.

    - `organization_id: optional string or null`

      Organization ID this activity is associated with

    - `organization_uuid: optional string or null`

      Organization UUID where the activity occurred. Null when the activity is not tied to an organization (for example, login and logout events or calls to the Compliance API).

    - `plugin_id: optional string or null`

      Identifier of the plugin that was disabled.

    - `plugin_name: optional string or null`

      Name of the plugin that was disabled.

  - `ClaudePluginEnabled object`

    User enabled a plugin for their account.

    - `type: optional "claude_plugin_enabled"`

      default: claude_plugin_enabled

    - `actor: APIActor or UserActor or UnauthenticatedUserActor or 9 more`

      - `APIActor object`

        - `type: optional "api_actor"`

          default: api_actor

        - `api_key_id: string`

        - `ip_address: string`

        - `user_agent: string`

      - `UserActor object`

        - `type: optional "user_actor"`

          default: user_actor

        - `email_address: string`

          format: email

        - `ip_address: string`

        - `user_agent: string`

        - `user_id: string`

      - `UnauthenticatedUserActor object`

        - `type: optional "unauthenticated_user_actor"`

          default: unauthenticated_user_actor

        - `ip_address: string`

        - `user_agent: string`

        - `unauthenticated_email_address: optional string or null`

          format: email

      - `AnthropicActor object`

        - `type: optional "anthropic_actor"`

          default: anthropic_actor

        - `email_address: optional string or null`

          format: email

      - `SystemActor object`

        Automated background processing performed by Anthropic systems, acting
        without a user or customer credential.

        - `type: optional "system_actor"`

          default: system_actor

        - `service: optional string or null`

          Name of the automated process that performed the action, when known.

      - `AgentActor object`

        An agent acting under its own identity rather than a user's.

        - `type: optional "agent_actor"`

          default: agent_actor

        - `agent_id: string`

          The agent's ID, such as "cagt_01HX...".

      - `AdminAPIKeyActor object`

        - `type: optional "admin_api_key_actor"`

          default: admin_api_key_actor

        - `admin_api_key_id: string`

        - `ip_address: string`

        - `user_agent: string`

      - `ServiceAccountActor object`

        - `type: optional "service_account_actor"`

          default: service_account_actor

        - `ip_address: string`

        - `service_account_id: string`

        - `user_agent: string`

      - `ScimDirectorySyncActor object`

        - `type: optional "scim_directory_sync_actor"`

          default: scim_directory_sync_actor

        - `directory_id: string`

        - `workos_event_id: string`

        - `idp_connection_type: optional string or null`

      - `FederatedIdentityActor object`

        A federated external workload authenticated via a verified OIDC token.

        Carries the verified issuer, subject, and audience claims from the
        presented JWT.

        - `type: optional "federated_identity_actor"`

          default: federated_identity_actor

        - `issuer: string`

        - `subject: string`

        - `audience: optional array of string`

        - `ip_address: optional string or null`

        - `user_agent: optional string or null`

      - `FederatedActor object`

        An external identity asserted by a trusted provider — a cloud-provider
        gateway or a customer-registered federation issuer — acting without an
        Anthropic-provisioned account or service account.

        - `type: optional "federated_actor"`

          default: federated_actor

        - `provider: Aws or Azure or Gcp or Oidc`

          - `Aws object`

            Asserting party: the AWS account the organization is bound to.

            - `type: optional "aws"`

              default: aws

            - `account_id: string`

            - `signed_principal: string`

              The AWS-signed ARN of the IAM principal that requested the token.

          - `Azure object`

            Asserting party: the Azure subscription the organization is bound to.

            - `type: optional "azure"`

              default: azure

            - `subscription_id: string`

          - `Gcp object`

            Asserting party: the GCP project the organization is bound to.

            - `type: optional "gcp"`

              default: gcp

            - `project_number: string`

          - `Oidc object`

            Asserting party: a customer-registered OIDC federation issuer.

            - `type: optional "oidc"`

              default: oidc

            - `issuer: optional string or null`

              The federation issuer's URL. Null when the presented credential failed verification.

        - `ip_address: optional string or null`

        - `subject: optional string or null`

          The provider's verified identifier for the caller; its form depends on the provider.

        - `user_agent: optional string or null`

      - `AttestedDeviceActor object`

        An attested mobile device authenticated via Apple App Attest.

        - `type: optional "attested_device_actor"`

          default: attested_device_actor

        - `external_client_id: string`

        - `kid_hash: string`

        - `ip_address: optional string or null`

        - `user_agent: optional string or null`

    - `id: optional string`

      Unique identifier for the activity e.g. 'activity_abcd1234'

    - `created_at: optional string`

      When this activity occurred.

      format: date-time

    - `marketplace_id: optional string or null`

      Identifier of the marketplace the plugin was installed from.

    - `organization_id: optional string or null`

      Organization ID this activity is associated with

    - `organization_uuid: optional string or null`

      Organization UUID where the activity occurred. Null when the activity is not tied to an organization (for example, login and logout events or calls to the Compliance API).

    - `plugin_id: optional string or null`

      Identifier of the plugin that was enabled.

    - `plugin_name: optional string or null`

      Name of the plugin that was enabled.

  - `PluginInstallationPreferenceUpdated object`

    An org admin changed the installation preference for a plugin.

    - `type: optional "plugin_installation_preference_updated"`

      default: plugin_installation_preference_updated

    - `actor: APIActor or UserActor or UnauthenticatedUserActor or 9 more`

      - `APIActor object`

        - `type: optional "api_actor"`

          default: api_actor

        - `api_key_id: string`

        - `ip_address: string`

        - `user_agent: string`

      - `UserActor object`

        - `type: optional "user_actor"`

          default: user_actor

        - `email_address: string`

          format: email

        - `ip_address: string`

        - `user_agent: string`

        - `user_id: string`

      - `UnauthenticatedUserActor object`

        - `type: optional "unauthenticated_user_actor"`

          default: unauthenticated_user_actor

        - `ip_address: string`

        - `user_agent: string`

        - `unauthenticated_email_address: optional string or null`

          format: email

      - `AnthropicActor object`

        - `type: optional "anthropic_actor"`

          default: anthropic_actor

        - `email_address: optional string or null`

          format: email

      - `SystemActor object`

        Automated background processing performed by Anthropic systems, acting
        without a user or customer credential.

        - `type: optional "system_actor"`

          default: system_actor

        - `service: optional string or null`

          Name of the automated process that performed the action, when known.

      - `AgentActor object`

        An agent acting under its own identity rather than a user's.

        - `type: optional "agent_actor"`

          default: agent_actor

        - `agent_id: string`

          The agent's ID, such as "cagt_01HX...".

      - `AdminAPIKeyActor object`

        - `type: optional "admin_api_key_actor"`

          default: admin_api_key_actor

        - `admin_api_key_id: string`

        - `ip_address: string`

        - `user_agent: string`

      - `ServiceAccountActor object`

        - `type: optional "service_account_actor"`

          default: service_account_actor

        - `ip_address: string`

        - `service_account_id: string`

        - `user_agent: string`

      - `ScimDirectorySyncActor object`

        - `type: optional "scim_directory_sync_actor"`

          default: scim_directory_sync_actor

        - `directory_id: string`

        - `workos_event_id: string`

        - `idp_connection_type: optional string or null`

      - `FederatedIdentityActor object`

        A federated external workload authenticated via a verified OIDC token.

        Carries the verified issuer, subject, and audience claims from the
        presented JWT.

        - `type: optional "federated_identity_actor"`

          default: federated_identity_actor

        - `issuer: string`

        - `subject: string`

        - `audience: optional array of string`

        - `ip_address: optional string or null`

        - `user_agent: optional string or null`

      - `FederatedActor object`

        An external identity asserted by a trusted provider — a cloud-provider
        gateway or a customer-registered federation issuer — acting without an
        Anthropic-provisioned account or service account.

        - `type: optional "federated_actor"`

          default: federated_actor

        - `provider: Aws or Azure or Gcp or Oidc`

          - `Aws object`

            Asserting party: the AWS account the organization is bound to.

            - `type: optional "aws"`

              default: aws

            - `account_id: string`

            - `signed_principal: string`

              The AWS-signed ARN of the IAM principal that requested the token.

          - `Azure object`

            Asserting party: the Azure subscription the organization is bound to.

            - `type: optional "azure"`

              default: azure

            - `subscription_id: string`

          - `Gcp object`

            Asserting party: the GCP project the organization is bound to.

            - `type: optional "gcp"`

              default: gcp

            - `project_number: string`

          - `Oidc object`

            Asserting party: a customer-registered OIDC federation issuer.

            - `type: optional "oidc"`

              default: oidc

            - `issuer: optional string or null`

              The federation issuer's URL. Null when the presented credential failed verification.

        - `ip_address: optional string or null`

        - `subject: optional string or null`

          The provider's verified identifier for the caller; its form depends on the provider.

        - `user_agent: optional string or null`

      - `AttestedDeviceActor object`

        An attested mobile device authenticated via Apple App Attest.

        - `type: optional "attested_device_actor"`

          default: attested_device_actor

        - `external_client_id: string`

        - `kid_hash: string`

        - `ip_address: optional string or null`

        - `user_agent: optional string or null`

    - `marketplace_id: string`

      Marketplace ID

    - `plugin_name: string`

      Plugin name

    - `id: optional string`

      Unique identifier for the activity e.g. 'activity_abcd1234'

    - `action: optional string or null`

      Action taken (e.g. 'deleted' for clearing an override)

    - `attestations: optional array of object`

      Legal attestations given with this change, such as "safe_for_phi"; empty when the request carried none.

      - `type: string`

        Attestation type, such as "safe_for_phi" (acceptance of the HIPAA notice shown for the change).

      - `content_hash: string`

        Digest of the legal text that was accepted, identifying its version, as the actor's client reported it (not verified against a known document).

    - `created_at: optional string`

      When this activity occurred.

      format: date-time

    - `group_id: optional string or null`

      Tagged group ID for group-level overrides (null for org-level)

    - `group_name: optional string or null`

      Group name for group-level overrides

    - `installation_preference: optional string or null`

      New installation preference value (set only when action is an update; null for delete actions)

    - `organization_id: optional string or null`

      Organization ID this activity is associated with

    - `organization_uuid: optional string or null`

      Organization UUID where the activity occurred. Null when the activity is not tied to an organization (for example, login and logout events or calls to the Compliance API).

    - `plugin_id: optional string or null`

      Identifier of the plugin that had this name in this marketplace when the change was made. May be null or absent on activities recorded before this field was introduced, or when the plugin could not be found, for example because it had already been deleted.

    - `previous_installation_preference: optional string or null`

      Installation preference value before this change, at the same level (organization or group); absent when none was set before

  - `ClaudePluginReplaced object`

    Plugin was replaced.

    - `type: optional "claude_plugin_replaced"`

      default: claude_plugin_replaced

    - `actor: APIActor or UserActor or UnauthenticatedUserActor or 9 more`

      - `APIActor object`

        - `type: optional "api_actor"`

          default: api_actor

        - `api_key_id: string`

        - `ip_address: string`

        - `user_agent: string`

      - `UserActor object`

        - `type: optional "user_actor"`

          default: user_actor

        - `email_address: string`

          format: email

        - `ip_address: string`

        - `user_agent: string`

        - `user_id: string`

      - `UnauthenticatedUserActor object`

        - `type: optional "unauthenticated_user_actor"`

          default: unauthenticated_user_actor

        - `ip_address: string`

        - `user_agent: string`

        - `unauthenticated_email_address: optional string or null`

          format: email

      - `AnthropicActor object`

        - `type: optional "anthropic_actor"`

          default: anthropic_actor

        - `email_address: optional string or null`

          format: email

      - `SystemActor object`

        Automated background processing performed by Anthropic systems, acting
        without a user or customer credential.

        - `type: optional "system_actor"`

          default: system_actor

        - `service: optional string or null`

          Name of the automated process that performed the action, when known.

      - `AgentActor object`

        An agent acting under its own identity rather than a user's.

        - `type: optional "agent_actor"`

          default: agent_actor

        - `agent_id: string`

          The agent's ID, such as "cagt_01HX...".

      - `AdminAPIKeyActor object`

        - `type: optional "admin_api_key_actor"`

          default: admin_api_key_actor

        - `admin_api_key_id: string`

        - `ip_address: string`

        - `user_agent: string`

      - `ServiceAccountActor object`

        - `type: optional "service_account_actor"`

          default: service_account_actor

        - `ip_address: string`

        - `service_account_id: string`

        - `user_agent: string`

      - `ScimDirectorySyncActor object`

        - `type: optional "scim_directory_sync_actor"`

          default: scim_directory_sync_actor

        - `directory_id: string`

        - `workos_event_id: string`

        - `idp_connection_type: optional string or null`

      - `FederatedIdentityActor object`

        A federated external workload authenticated via a verified OIDC token.

        Carries the verified issuer, subject, and audience claims from the
        presented JWT.

        - `type: optional "federated_identity_actor"`

          default: federated_identity_actor

        - `issuer: string`

        - `subject: string`

        - `audience: optional array of string`

        - `ip_address: optional string or null`

        - `user_agent: optional string or null`

      - `FederatedActor object`

        An external identity asserted by a trusted provider — a cloud-provider
        gateway or a customer-registered federation issuer — acting without an
        Anthropic-provisioned account or service account.

        - `type: optional "federated_actor"`

          default: federated_actor

        - `provider: Aws or Azure or Gcp or Oidc`

          - `Aws object`

            Asserting party: the AWS account the organization is bound to.

            - `type: optional "aws"`

              default: aws

            - `account_id: string`

            - `signed_principal: string`

              The AWS-signed ARN of the IAM principal that requested the token.

          - `Azure object`

            Asserting party: the Azure subscription the organization is bound to.

            - `type: optional "azure"`

              default: azure

            - `subscription_id: string`

          - `Gcp object`

            Asserting party: the GCP project the organization is bound to.

            - `type: optional "gcp"`

              default: gcp

            - `project_number: string`

          - `Oidc object`

            Asserting party: a customer-registered OIDC federation issuer.

            - `type: optional "oidc"`

              default: oidc

            - `issuer: optional string or null`

              The federation issuer's URL. Null when the presented credential failed verification.

        - `ip_address: optional string or null`

        - `subject: optional string or null`

          The provider's verified identifier for the caller; its form depends on the provider.

        - `user_agent: optional string or null`

      - `AttestedDeviceActor object`

        An attested mobile device authenticated via Apple App Attest.

        - `type: optional "attested_device_actor"`

          default: attested_device_actor

        - `external_client_id: string`

        - `kid_hash: string`

        - `ip_address: optional string or null`

        - `user_agent: optional string or null`

    - `id: optional string`

      Unique identifier for the activity e.g. 'activity_abcd1234'

    - `created_at: optional string`

      When this activity occurred.

      format: date-time

    - `organization_id: optional string or null`

      Organization ID this activity is associated with

    - `organization_uuid: optional string or null`

      Organization UUID where the activity occurred. Null when the activity is not tied to an organization (for example, login and logout events or calls to the Compliance API).

    - `plugin_id: optional string or null`

    - `plugin_name: optional string or null`

  - `ClaudePluginSecurityScanCompleted object`

    A security scan of a plugin completed and produced a verdict.

    - `type: optional "claude_plugin_security_scan_completed"`

      default: claude_plugin_security_scan_completed

    - `actor: APIActor or UserActor or UnauthenticatedUserActor or 9 more`

      - `APIActor object`

        - `type: optional "api_actor"`

          default: api_actor

        - `api_key_id: string`

        - `ip_address: string`

        - `user_agent: string`

      - `UserActor object`

        - `type: optional "user_actor"`

          default: user_actor

        - `email_address: string`

          format: email

        - `ip_address: string`

        - `user_agent: string`

        - `user_id: string`

      - `UnauthenticatedUserActor object`

        - `type: optional "unauthenticated_user_actor"`

          default: unauthenticated_user_actor

        - `ip_address: string`

        - `user_agent: string`

        - `unauthenticated_email_address: optional string or null`

          format: email

      - `AnthropicActor object`

        - `type: optional "anthropic_actor"`

          default: anthropic_actor

        - `email_address: optional string or null`

          format: email

      - `SystemActor object`

        Automated background processing performed by Anthropic systems, acting
        without a user or customer credential.

        - `type: optional "system_actor"`

          default: system_actor

        - `service: optional string or null`

          Name of the automated process that performed the action, when known.

      - `AgentActor object`

        An agent acting under its own identity rather than a user's.

        - `type: optional "agent_actor"`

          default: agent_actor

        - `agent_id: string`

          The agent's ID, such as "cagt_01HX...".

      - `AdminAPIKeyActor object`

        - `type: optional "admin_api_key_actor"`

          default: admin_api_key_actor

        - `admin_api_key_id: string`

        - `ip_address: string`

        - `user_agent: string`

      - `ServiceAccountActor object`

        - `type: optional "service_account_actor"`

          default: service_account_actor

        - `ip_address: string`

        - `service_account_id: string`

        - `user_agent: string`

      - `ScimDirectorySyncActor object`

        - `type: optional "scim_directory_sync_actor"`

          default: scim_directory_sync_actor

        - `directory_id: string`

        - `workos_event_id: string`

        - `idp_connection_type: optional string or null`

      - `FederatedIdentityActor object`

        A federated external workload authenticated via a verified OIDC token.

        Carries the verified issuer, subject, and audience claims from the
        presented JWT.

        - `type: optional "federated_identity_actor"`

          default: federated_identity_actor

        - `issuer: string`

        - `subject: string`

        - `audience: optional array of string`

        - `ip_address: optional string or null`

        - `user_agent: optional string or null`

      - `FederatedActor object`

        An external identity asserted by a trusted provider — a cloud-provider
        gateway or a customer-registered federation issuer — acting without an
        Anthropic-provisioned account or service account.

        - `type: optional "federated_actor"`

          default: federated_actor

        - `provider: Aws or Azure or Gcp or Oidc`

          - `Aws object`

            Asserting party: the AWS account the organization is bound to.

            - `type: optional "aws"`

              default: aws

            - `account_id: string`

            - `signed_principal: string`

              The AWS-signed ARN of the IAM principal that requested the token.

          - `Azure object`

            Asserting party: the Azure subscription the organization is bound to.

            - `type: optional "azure"`

              default: azure

            - `subscription_id: string`

          - `Gcp object`

            Asserting party: the GCP project the organization is bound to.

            - `type: optional "gcp"`

              default: gcp

            - `project_number: string`

          - `Oidc object`

            Asserting party: a customer-registered OIDC federation issuer.

            - `type: optional "oidc"`

              default: oidc

            - `issuer: optional string or null`

              The federation issuer's URL. Null when the presented credential failed verification.

        - `ip_address: optional string or null`

        - `subject: optional string or null`

          The provider's verified identifier for the caller; its form depends on the provider.

        - `user_agent: optional string or null`

      - `AttestedDeviceActor object`

        An attested mobile device authenticated via Apple App Attest.

        - `type: optional "attested_device_actor"`

          default: attested_device_actor

        - `external_client_id: string`

        - `kid_hash: string`

        - `ip_address: optional string or null`

        - `user_agent: optional string or null`

    - `scan_id: string`

      Identifier of the security scan.

    - `verdict: "fail" or "pass" or "unknown" or 2 more`

      Verdict the scan produced.

      - `"fail"`

      - `"pass"`

      - `"unknown"`

      - `"unspecified"`

      - `"warn"`

    - `id: optional string`

      Unique identifier for the activity e.g. 'activity_abcd1234'

    - `created_at: optional string`

      When this activity occurred.

      format: date-time

    - `organization_id: optional string or null`

      Organization ID this activity is associated with

    - `organization_uuid: optional string or null`

      Organization UUID where the activity occurred. Null when the activity is not tied to an organization (for example, login and logout events or calls to the Compliance API).

    - `plugin_id: optional string or null`

      Identifier of the plugin that was scanned.

    - `plugin_name: optional string or null`

      Name of the plugin that was scanned.

    - `plugin_version: optional string or null`

      Version of the plugin that was scanned.

  - `ClaudePluginUpdated object`

    Plugin was updated.

    - `type: optional "claude_plugin_updated"`

      default: claude_plugin_updated

    - `actor: APIActor or UserActor or UnauthenticatedUserActor or 9 more`

      - `APIActor object`

        - `type: optional "api_actor"`

          default: api_actor

        - `api_key_id: string`

        - `ip_address: string`

        - `user_agent: string`

      - `UserActor object`

        - `type: optional "user_actor"`

          default: user_actor

        - `email_address: string`

          format: email

        - `ip_address: string`

        - `user_agent: string`

        - `user_id: string`

      - `UnauthenticatedUserActor object`

        - `type: optional "unauthenticated_user_actor"`

          default: unauthenticated_user_actor

        - `ip_address: string`

        - `user_agent: string`

        - `unauthenticated_email_address: optional string or null`

          format: email

      - `AnthropicActor object`

        - `type: optional "anthropic_actor"`

          default: anthropic_actor

        - `email_address: optional string or null`

          format: email

      - `SystemActor object`

        Automated background processing performed by Anthropic systems, acting
        without a user or customer credential.

        - `type: optional "system_actor"`

          default: system_actor

        - `service: optional string or null`

          Name of the automated process that performed the action, when known.

      - `AgentActor object`

        An agent acting under its own identity rather than a user's.

        - `type: optional "agent_actor"`

          default: agent_actor

        - `agent_id: string`

          The agent's ID, such as "cagt_01HX...".

      - `AdminAPIKeyActor object`

        - `type: optional "admin_api_key_actor"`

          default: admin_api_key_actor

        - `admin_api_key_id: string`

        - `ip_address: string`

        - `user_agent: string`

      - `ServiceAccountActor object`

        - `type: optional "service_account_actor"`

          default: service_account_actor

        - `ip_address: string`

        - `service_account_id: string`

        - `user_agent: string`

      - `ScimDirectorySyncActor object`

        - `type: optional "scim_directory_sync_actor"`

          default: scim_directory_sync_actor

        - `directory_id: string`

        - `workos_event_id: string`

        - `idp_connection_type: optional string or null`

      - `FederatedIdentityActor object`

        A federated external workload authenticated via a verified OIDC token.

        Carries the verified issuer, subject, and audience claims from the
        presented JWT.

        - `type: optional "federated_identity_actor"`

          default: federated_identity_actor

        - `issuer: string`

        - `subject: string`

        - `audience: optional array of string`

        - `ip_address: optional string or null`

        - `user_agent: optional string or null`

      - `FederatedActor object`

        An external identity asserted by a trusted provider — a cloud-provider
        gateway or a customer-registered federation issuer — acting without an
        Anthropic-provisioned account or service account.

        - `type: optional "federated_actor"`

          default: federated_actor

        - `provider: Aws or Azure or Gcp or Oidc`

          - `Aws object`

            Asserting party: the AWS account the organization is bound to.

            - `type: optional "aws"`

              default: aws

            - `account_id: string`

            - `signed_principal: string`

              The AWS-signed ARN of the IAM principal that requested the token.

          - `Azure object`

            Asserting party: the Azure subscription the organization is bound to.

            - `type: optional "azure"`

              default: azure

            - `subscription_id: string`

          - `Gcp object`

            Asserting party: the GCP project the organization is bound to.

            - `type: optional "gcp"`

              default: gcp

            - `project_number: string`

          - `Oidc object`

            Asserting party: a customer-registered OIDC federation issuer.

            - `type: optional "oidc"`

              default: oidc

            - `issuer: optional string or null`

              The federation issuer's URL. Null when the presented credential failed verification.

        - `ip_address: optional string or null`

        - `subject: optional string or null`

          The provider's verified identifier for the caller; its form depends on the provider.

        - `user_agent: optional string or null`

      - `AttestedDeviceActor object`

        An attested mobile device authenticated via Apple App Attest.

        - `type: optional "attested_device_actor"`

          default: attested_device_actor

        - `external_client_id: string`

        - `kid_hash: string`

        - `ip_address: optional string or null`

        - `user_agent: optional string or null`

    - `id: optional string`

      Unique identifier for the activity e.g. 'activity_abcd1234'

    - `created_at: optional string`

      When this activity occurred.

      format: date-time

    - `organization_id: optional string or null`

      Organization ID this activity is associated with

    - `organization_uuid: optional string or null`

      Organization UUID where the activity occurred. Null when the activity is not tied to an organization (for example, login and logout events or calls to the Compliance API).

    - `plugin_id: optional string or null`

    - `plugin_name: optional string or null`

  - `PrepaidAutoRechargeDisabled object`

    Auto-recharge was disabled for API prepaid org.

    - `type: optional "prepaid_auto_recharge_disabled"`

      default: prepaid_auto_recharge_disabled

    - `actor: APIActor or UserActor or UnauthenticatedUserActor or 9 more`

      - `APIActor object`

        - `type: optional "api_actor"`

          default: api_actor

        - `api_key_id: string`

        - `ip_address: string`

        - `user_agent: string`

      - `UserActor object`

        - `type: optional "user_actor"`

          default: user_actor

        - `email_address: string`

          format: email

        - `ip_address: string`

        - `user_agent: string`

        - `user_id: string`

      - `UnauthenticatedUserActor object`

        - `type: optional "unauthenticated_user_actor"`

          default: unauthenticated_user_actor

        - `ip_address: string`

        - `user_agent: string`

        - `unauthenticated_email_address: optional string or null`

          format: email

      - `AnthropicActor object`

        - `type: optional "anthropic_actor"`

          default: anthropic_actor

        - `email_address: optional string or null`

          format: email

      - `SystemActor object`

        Automated background processing performed by Anthropic systems, acting
        without a user or customer credential.

        - `type: optional "system_actor"`

          default: system_actor

        - `service: optional string or null`

          Name of the automated process that performed the action, when known.

      - `AgentActor object`

        An agent acting under its own identity rather than a user's.

        - `type: optional "agent_actor"`

          default: agent_actor

        - `agent_id: string`

          The agent's ID, such as "cagt_01HX...".

      - `AdminAPIKeyActor object`

        - `type: optional "admin_api_key_actor"`

          default: admin_api_key_actor

        - `admin_api_key_id: string`

        - `ip_address: string`

        - `user_agent: string`

      - `ServiceAccountActor object`

        - `type: optional "service_account_actor"`

          default: service_account_actor

        - `ip_address: string`

        - `service_account_id: string`

        - `user_agent: string`

      - `ScimDirectorySyncActor object`

        - `type: optional "scim_directory_sync_actor"`

          default: scim_directory_sync_actor

        - `directory_id: string`

        - `workos_event_id: string`

        - `idp_connection_type: optional string or null`

      - `FederatedIdentityActor object`

        A federated external workload authenticated via a verified OIDC token.

        Carries the verified issuer, subject, and audience claims from the
        presented JWT.

        - `type: optional "federated_identity_actor"`

          default: federated_identity_actor

        - `issuer: string`

        - `subject: string`

        - `audience: optional array of string`

        - `ip_address: optional string or null`

        - `user_agent: optional string or null`

      - `FederatedActor object`

        An external identity asserted by a trusted provider — a cloud-provider
        gateway or a customer-registered federation issuer — acting without an
        Anthropic-provisioned account or service account.

        - `type: optional "federated_actor"`

          default: federated_actor

        - `provider: Aws or Azure or Gcp or Oidc`

          - `Aws object`

            Asserting party: the AWS account the organization is bound to.

            - `type: optional "aws"`

              default: aws

            - `account_id: string`

            - `signed_principal: string`

              The AWS-signed ARN of the IAM principal that requested the token.

          - `Azure object`

            Asserting party: the Azure subscription the organization is bound to.

            - `type: optional "azure"`

              default: azure

            - `subscription_id: string`

          - `Gcp object`

            Asserting party: the GCP project the organization is bound to.

            - `type: optional "gcp"`

              default: gcp

            - `project_number: string`

          - `Oidc object`

            Asserting party: a customer-registered OIDC federation issuer.

            - `type: optional "oidc"`

              default: oidc

            - `issuer: optional string or null`

              The federation issuer's URL. Null when the presented credential failed verification.

        - `ip_address: optional string or null`

        - `subject: optional string or null`

          The provider's verified identifier for the caller; its form depends on the provider.

        - `user_agent: optional string or null`

      - `AttestedDeviceActor object`

        An attested mobile device authenticated via Apple App Attest.

        - `type: optional "attested_device_actor"`

          default: attested_device_actor

        - `external_client_id: string`

        - `kid_hash: string`

        - `ip_address: optional string or null`

        - `user_agent: optional string or null`

    - `id: optional string`

      Unique identifier for the activity e.g. 'activity_abcd1234'

    - `created_at: optional string`

      When this activity occurred.

      format: date-time

    - `organization_id: optional string or null`

      Organization ID this activity is associated with

    - `organization_uuid: optional string or null`

      Organization UUID where the activity occurred. Null when the activity is not tied to an organization (for example, login and logout events or calls to the Compliance API).

  - `PrepaidAutoRechargeUpdated object`

    Auto-recharge settings were updated for API prepaid org.

    - `type: optional "prepaid_auto_recharge_updated"`

      default: prepaid_auto_recharge_updated

    - `actor: APIActor or UserActor or UnauthenticatedUserActor or 9 more`

      - `APIActor object`

        - `type: optional "api_actor"`

          default: api_actor

        - `api_key_id: string`

        - `ip_address: string`

        - `user_agent: string`

      - `UserActor object`

        - `type: optional "user_actor"`

          default: user_actor

        - `email_address: string`

          format: email

        - `ip_address: string`

        - `user_agent: string`

        - `user_id: string`

      - `UnauthenticatedUserActor object`

        - `type: optional "unauthenticated_user_actor"`

          default: unauthenticated_user_actor

        - `ip_address: string`

        - `user_agent: string`

        - `unauthenticated_email_address: optional string or null`

          format: email

      - `AnthropicActor object`

        - `type: optional "anthropic_actor"`

          default: anthropic_actor

        - `email_address: optional string or null`

          format: email

      - `SystemActor object`

        Automated background processing performed by Anthropic systems, acting
        without a user or customer credential.

        - `type: optional "system_actor"`

          default: system_actor

        - `service: optional string or null`

          Name of the automated process that performed the action, when known.

      - `AgentActor object`

        An agent acting under its own identity rather than a user's.

        - `type: optional "agent_actor"`

          default: agent_actor

        - `agent_id: string`

          The agent's ID, such as "cagt_01HX...".

      - `AdminAPIKeyActor object`

        - `type: optional "admin_api_key_actor"`

          default: admin_api_key_actor

        - `admin_api_key_id: string`

        - `ip_address: string`

        - `user_agent: string`

      - `ServiceAccountActor object`

        - `type: optional "service_account_actor"`

          default: service_account_actor

        - `ip_address: string`

        - `service_account_id: string`

        - `user_agent: string`

      - `ScimDirectorySyncActor object`

        - `type: optional "scim_directory_sync_actor"`

          default: scim_directory_sync_actor

        - `directory_id: string`

        - `workos_event_id: string`

        - `idp_connection_type: optional string or null`

      - `FederatedIdentityActor object`

        A federated external workload authenticated via a verified OIDC token.

        Carries the verified issuer, subject, and audience claims from the
        presented JWT.

        - `type: optional "federated_identity_actor"`

          default: federated_identity_actor

        - `issuer: string`

        - `subject: string`

        - `audience: optional array of string`

        - `ip_address: optional string or null`

        - `user_agent: optional string or null`

      - `FederatedActor object`

        An external identity asserted by a trusted provider — a cloud-provider
        gateway or a customer-registered federation issuer — acting without an
        Anthropic-provisioned account or service account.

        - `type: optional "federated_actor"`

          default: federated_actor

        - `provider: Aws or Azure or Gcp or Oidc`

          - `Aws object`

            Asserting party: the AWS account the organization is bound to.

            - `type: optional "aws"`

              default: aws

            - `account_id: string`

            - `signed_principal: string`

              The AWS-signed ARN of the IAM principal that requested the token.

          - `Azure object`

            Asserting party: the Azure subscription the organization is bound to.

            - `type: optional "azure"`

              default: azure

            - `subscription_id: string`

          - `Gcp object`

            Asserting party: the GCP project the organization is bound to.

            - `type: optional "gcp"`

              default: gcp

            - `project_number: string`

          - `Oidc object`

            Asserting party: a customer-registered OIDC federation issuer.

            - `type: optional "oidc"`

              default: oidc

            - `issuer: optional string or null`

              The federation issuer's URL. Null when the presented credential failed verification.

        - `ip_address: optional string or null`

        - `subject: optional string or null`

          The provider's verified identifier for the caller; its form depends on the provider.

        - `user_agent: optional string or null`

      - `AttestedDeviceActor object`

        An attested mobile device authenticated via Apple App Attest.

        - `type: optional "attested_device_actor"`

          default: attested_device_actor

        - `external_client_id: string`

        - `kid_hash: string`

        - `ip_address: optional string or null`

        - `user_agent: optional string or null`

    - `id: optional string`

      Unique identifier for the activity e.g. 'activity_abcd1234'

    - `created_at: optional string`

      When this activity occurred.

      format: date-time

    - `organization_id: optional string or null`

      Organization ID this activity is associated with

    - `organization_uuid: optional string or null`

      Organization UUID where the activity occurred. Null when the activity is not tied to an organization (for example, login and logout events or calls to the Compliance API).

    - `target_amount: optional number or null`

      Target recharge amount in minor units.

    - `threshold_amount: optional number or null`

      Threshold amount to trigger recharge in minor units.

  - `PrepaidExtraUsageAutoReloadDisabled object`

    Prepaid usage credit auto-reload was disabled.

    - `type: optional "prepaid_extra_usage_auto_reload_disabled"`

      default: prepaid_extra_usage_auto_reload_disabled

    - `actor: APIActor or UserActor or UnauthenticatedUserActor or 9 more`

      - `APIActor object`

        - `type: optional "api_actor"`

          default: api_actor

        - `api_key_id: string`

        - `ip_address: string`

        - `user_agent: string`

      - `UserActor object`

        - `type: optional "user_actor"`

          default: user_actor

        - `email_address: string`

          format: email

        - `ip_address: string`

        - `user_agent: string`

        - `user_id: string`

      - `UnauthenticatedUserActor object`

        - `type: optional "unauthenticated_user_actor"`

          default: unauthenticated_user_actor

        - `ip_address: string`

        - `user_agent: string`

        - `unauthenticated_email_address: optional string or null`

          format: email

      - `AnthropicActor object`

        - `type: optional "anthropic_actor"`

          default: anthropic_actor

        - `email_address: optional string or null`

          format: email

      - `SystemActor object`

        Automated background processing performed by Anthropic systems, acting
        without a user or customer credential.

        - `type: optional "system_actor"`

          default: system_actor

        - `service: optional string or null`

          Name of the automated process that performed the action, when known.

      - `AgentActor object`

        An agent acting under its own identity rather than a user's.

        - `type: optional "agent_actor"`

          default: agent_actor

        - `agent_id: string`

          The agent's ID, such as "cagt_01HX...".

      - `AdminAPIKeyActor object`

        - `type: optional "admin_api_key_actor"`

          default: admin_api_key_actor

        - `admin_api_key_id: string`

        - `ip_address: string`

        - `user_agent: string`

      - `ServiceAccountActor object`

        - `type: optional "service_account_actor"`

          default: service_account_actor

        - `ip_address: string`

        - `service_account_id: string`

        - `user_agent: string`

      - `ScimDirectorySyncActor object`

        - `type: optional "scim_directory_sync_actor"`

          default: scim_directory_sync_actor

        - `directory_id: string`

        - `workos_event_id: string`

        - `idp_connection_type: optional string or null`

      - `FederatedIdentityActor object`

        A federated external workload authenticated via a verified OIDC token.

        Carries the verified issuer, subject, and audience claims from the
        presented JWT.

        - `type: optional "federated_identity_actor"`

          default: federated_identity_actor

        - `issuer: string`

        - `subject: string`

        - `audience: optional array of string`

        - `ip_address: optional string or null`

        - `user_agent: optional string or null`

      - `FederatedActor object`

        An external identity asserted by a trusted provider — a cloud-provider
        gateway or a customer-registered federation issuer — acting without an
        Anthropic-provisioned account or service account.

        - `type: optional "federated_actor"`

          default: federated_actor

        - `provider: Aws or Azure or Gcp or Oidc`

          - `Aws object`

            Asserting party: the AWS account the organization is bound to.

            - `type: optional "aws"`

              default: aws

            - `account_id: string`

            - `signed_principal: string`

              The AWS-signed ARN of the IAM principal that requested the token.

          - `Azure object`

            Asserting party: the Azure subscription the organization is bound to.

            - `type: optional "azure"`

              default: azure

            - `subscription_id: string`

          - `Gcp object`

            Asserting party: the GCP project the organization is bound to.

            - `type: optional "gcp"`

              default: gcp

            - `project_number: string`

          - `Oidc object`

            Asserting party: a customer-registered OIDC federation issuer.

            - `type: optional "oidc"`

              default: oidc

            - `issuer: optional string or null`

              The federation issuer's URL. Null when the presented credential failed verification.

        - `ip_address: optional string or null`

        - `subject: optional string or null`

          The provider's verified identifier for the caller; its form depends on the provider.

        - `user_agent: optional string or null`

      - `AttestedDeviceActor object`

        An attested mobile device authenticated via Apple App Attest.

        - `type: optional "attested_device_actor"`

          default: attested_device_actor

        - `external_client_id: string`

        - `kid_hash: string`

        - `ip_address: optional string or null`

        - `user_agent: optional string or null`

    - `id: optional string`

      Unique identifier for the activity e.g. 'activity_abcd1234'

    - `created_at: optional string`

      When this activity occurred.

      format: date-time

    - `organization_id: optional string or null`

      Organization ID this activity is associated with

    - `organization_uuid: optional string or null`

      Organization UUID where the activity occurred. Null when the activity is not tied to an organization (for example, login and logout events or calls to the Compliance API).

  - `PrepaidExtraUsageAutoReloadEnabled object`

    Prepaid usage credit auto-reload was enabled.

    - `type: optional "prepaid_extra_usage_auto_reload_enabled"`

      default: prepaid_extra_usage_auto_reload_enabled

    - `actor: APIActor or UserActor or UnauthenticatedUserActor or 9 more`

      - `APIActor object`

        - `type: optional "api_actor"`

          default: api_actor

        - `api_key_id: string`

        - `ip_address: string`

        - `user_agent: string`

      - `UserActor object`

        - `type: optional "user_actor"`

          default: user_actor

        - `email_address: string`

          format: email

        - `ip_address: string`

        - `user_agent: string`

        - `user_id: string`

      - `UnauthenticatedUserActor object`

        - `type: optional "unauthenticated_user_actor"`

          default: unauthenticated_user_actor

        - `ip_address: string`

        - `user_agent: string`

        - `unauthenticated_email_address: optional string or null`

          format: email

      - `AnthropicActor object`

        - `type: optional "anthropic_actor"`

          default: anthropic_actor

        - `email_address: optional string or null`

          format: email

      - `SystemActor object`

        Automated background processing performed by Anthropic systems, acting
        without a user or customer credential.

        - `type: optional "system_actor"`

          default: system_actor

        - `service: optional string or null`

          Name of the automated process that performed the action, when known.

      - `AgentActor object`

        An agent acting under its own identity rather than a user's.

        - `type: optional "agent_actor"`

          default: agent_actor

        - `agent_id: string`

          The agent's ID, such as "cagt_01HX...".

      - `AdminAPIKeyActor object`

        - `type: optional "admin_api_key_actor"`

          default: admin_api_key_actor

        - `admin_api_key_id: string`

        - `ip_address: string`

        - `user_agent: string`

      - `ServiceAccountActor object`

        - `type: optional "service_account_actor"`

          default: service_account_actor

        - `ip_address: string`

        - `service_account_id: string`

        - `user_agent: string`

      - `ScimDirectorySyncActor object`

        - `type: optional "scim_directory_sync_actor"`

          default: scim_directory_sync_actor

        - `directory_id: string`

        - `workos_event_id: string`

        - `idp_connection_type: optional string or null`

      - `FederatedIdentityActor object`

        A federated external workload authenticated via a verified OIDC token.

        Carries the verified issuer, subject, and audience claims from the
        presented JWT.

        - `type: optional "federated_identity_actor"`

          default: federated_identity_actor

        - `issuer: string`

        - `subject: string`

        - `audience: optional array of string`

        - `ip_address: optional string or null`

        - `user_agent: optional string or null`

      - `FederatedActor object`

        An external identity asserted by a trusted provider — a cloud-provider
        gateway or a customer-registered federation issuer — acting without an
        Anthropic-provisioned account or service account.

        - `type: optional "federated_actor"`

          default: federated_actor

        - `provider: Aws or Azure or Gcp or Oidc`

          - `Aws object`

            Asserting party: the AWS account the organization is bound to.

            - `type: optional "aws"`

              default: aws

            - `account_id: string`

            - `signed_principal: string`

              The AWS-signed ARN of the IAM principal that requested the token.

          - `Azure object`

            Asserting party: the Azure subscription the organization is bound to.

            - `type: optional "azure"`

              default: azure

            - `subscription_id: string`

          - `Gcp object`

            Asserting party: the GCP project the organization is bound to.

            - `type: optional "gcp"`

              default: gcp

            - `project_number: string`

          - `Oidc object`

            Asserting party: a customer-registered OIDC federation issuer.

            - `type: optional "oidc"`

              default: oidc

            - `issuer: optional string or null`

              The federation issuer's URL. Null when the presented credential failed verification.

        - `ip_address: optional string or null`

        - `subject: optional string or null`

          The provider's verified identifier for the caller; its form depends on the provider.

        - `user_agent: optional string or null`

      - `AttestedDeviceActor object`

        An attested mobile device authenticated via Apple App Attest.

        - `type: optional "attested_device_actor"`

          default: attested_device_actor

        - `external_client_id: string`

        - `kid_hash: string`

        - `ip_address: optional string or null`

        - `user_agent: optional string or null`

    - `id: optional string`

      Unique identifier for the activity e.g. 'activity_abcd1234'

    - `created_at: optional string`

      When this activity occurred.

      format: date-time

    - `organization_id: optional string or null`

      Organization ID this activity is associated with

    - `organization_uuid: optional string or null`

      Organization UUID where the activity occurred. Null when the activity is not tied to an organization (for example, login and logout events or calls to the Compliance API).

  - `PrepaidExtraUsageAutoReloadSettingsUpdated object`

    Prepaid usage credit auto-reload settings were updated.

    - `type: optional "prepaid_extra_usage_auto_reload_settings_updated"`

      default: prepaid_extra_usage_auto_reload_settings_updated

    - `actor: APIActor or UserActor or UnauthenticatedUserActor or 9 more`

      - `APIActor object`

        - `type: optional "api_actor"`

          default: api_actor

        - `api_key_id: string`

        - `ip_address: string`

        - `user_agent: string`

      - `UserActor object`

        - `type: optional "user_actor"`

          default: user_actor

        - `email_address: string`

          format: email

        - `ip_address: string`

        - `user_agent: string`

        - `user_id: string`

      - `UnauthenticatedUserActor object`

        - `type: optional "unauthenticated_user_actor"`

          default: unauthenticated_user_actor

        - `ip_address: string`

        - `user_agent: string`

        - `unauthenticated_email_address: optional string or null`

          format: email

      - `AnthropicActor object`

        - `type: optional "anthropic_actor"`

          default: anthropic_actor

        - `email_address: optional string or null`

          format: email

      - `SystemActor object`

        Automated background processing performed by Anthropic systems, acting
        without a user or customer credential.

        - `type: optional "system_actor"`

          default: system_actor

        - `service: optional string or null`

          Name of the automated process that performed the action, when known.

      - `AgentActor object`

        An agent acting under its own identity rather than a user's.

        - `type: optional "agent_actor"`

          default: agent_actor

        - `agent_id: string`

          The agent's ID, such as "cagt_01HX...".

      - `AdminAPIKeyActor object`

        - `type: optional "admin_api_key_actor"`

          default: admin_api_key_actor

        - `admin_api_key_id: string`

        - `ip_address: string`

        - `user_agent: string`

      - `ServiceAccountActor object`

        - `type: optional "service_account_actor"`

          default: service_account_actor

        - `ip_address: string`

        - `service_account_id: string`

        - `user_agent: string`

      - `ScimDirectorySyncActor object`

        - `type: optional "scim_directory_sync_actor"`

          default: scim_directory_sync_actor

        - `directory_id: string`

        - `workos_event_id: string`

        - `idp_connection_type: optional string or null`

      - `FederatedIdentityActor object`

        A federated external workload authenticated via a verified OIDC token.

        Carries the verified issuer, subject, and audience claims from the
        presented JWT.

        - `type: optional "federated_identity_actor"`

          default: federated_identity_actor

        - `issuer: string`

        - `subject: string`

        - `audience: optional array of string`

        - `ip_address: optional string or null`

        - `user_agent: optional string or null`

      - `FederatedActor object`

        An external identity asserted by a trusted provider — a cloud-provider
        gateway or a customer-registered federation issuer — acting without an
        Anthropic-provisioned account or service account.

        - `type: optional "federated_actor"`

          default: federated_actor

        - `provider: Aws or Azure or Gcp or Oidc`

          - `Aws object`

            Asserting party: the AWS account the organization is bound to.

            - `type: optional "aws"`

              default: aws

            - `account_id: string`

            - `signed_principal: string`

              The AWS-signed ARN of the IAM principal that requested the token.

          - `Azure object`

            Asserting party: the Azure subscription the organization is bound to.

            - `type: optional "azure"`

              default: azure

            - `subscription_id: string`

          - `Gcp object`

            Asserting party: the GCP project the organization is bound to.

            - `type: optional "gcp"`

              default: gcp

            - `project_number: string`

          - `Oidc object`

            Asserting party: a customer-registered OIDC federation issuer.

            - `type: optional "oidc"`

              default: oidc

            - `issuer: optional string or null`

              The federation issuer's URL. Null when the presented credential failed verification.

        - `ip_address: optional string or null`

        - `subject: optional string or null`

          The provider's verified identifier for the caller; its form depends on the provider.

        - `user_agent: optional string or null`

      - `AttestedDeviceActor object`

        An attested mobile device authenticated via Apple App Attest.

        - `type: optional "attested_device_actor"`

          default: attested_device_actor

        - `external_client_id: string`

        - `kid_hash: string`

        - `ip_address: optional string or null`

        - `user_agent: optional string or null`

    - `id: optional string`

      Unique identifier for the activity e.g. 'activity_abcd1234'

    - `created_at: optional string`

      When this activity occurred.

      format: date-time

    - `organization_id: optional string or null`

      Organization ID this activity is associated with

    - `organization_uuid: optional string or null`

      Organization UUID where the activity occurred. Null when the activity is not tied to an organization (for example, login and logout events or calls to the Compliance API).

  - `PrimaryOwnerTransferred object`

    Primary owner role was transferred to another org member.

    - `type: optional "primary_owner_transferred"`

      default: primary_owner_transferred

    - `actor: APIActor or UserActor or UnauthenticatedUserActor or 9 more`

      - `APIActor object`

        - `type: optional "api_actor"`

          default: api_actor

        - `api_key_id: string`

        - `ip_address: string`

        - `user_agent: string`

      - `UserActor object`

        - `type: optional "user_actor"`

          default: user_actor

        - `email_address: string`

          format: email

        - `ip_address: string`

        - `user_agent: string`

        - `user_id: string`

      - `UnauthenticatedUserActor object`

        - `type: optional "unauthenticated_user_actor"`

          default: unauthenticated_user_actor

        - `ip_address: string`

        - `user_agent: string`

        - `unauthenticated_email_address: optional string or null`

          format: email

      - `AnthropicActor object`

        - `type: optional "anthropic_actor"`

          default: anthropic_actor

        - `email_address: optional string or null`

          format: email

      - `SystemActor object`

        Automated background processing performed by Anthropic systems, acting
        without a user or customer credential.

        - `type: optional "system_actor"`

          default: system_actor

        - `service: optional string or null`

          Name of the automated process that performed the action, when known.

      - `AgentActor object`

        An agent acting under its own identity rather than a user's.

        - `type: optional "agent_actor"`

          default: agent_actor

        - `agent_id: string`

          The agent's ID, such as "cagt_01HX...".

      - `AdminAPIKeyActor object`

        - `type: optional "admin_api_key_actor"`

          default: admin_api_key_actor

        - `admin_api_key_id: string`

        - `ip_address: string`

        - `user_agent: string`

      - `ServiceAccountActor object`

        - `type: optional "service_account_actor"`

          default: service_account_actor

        - `ip_address: string`

        - `service_account_id: string`

        - `user_agent: string`

      - `ScimDirectorySyncActor object`

        - `type: optional "scim_directory_sync_actor"`

          default: scim_directory_sync_actor

        - `directory_id: string`

        - `workos_event_id: string`

        - `idp_connection_type: optional string or null`

      - `FederatedIdentityActor object`

        A federated external workload authenticated via a verified OIDC token.

        Carries the verified issuer, subject, and audience claims from the
        presented JWT.

        - `type: optional "federated_identity_actor"`

          default: federated_identity_actor

        - `issuer: string`

        - `subject: string`

        - `audience: optional array of string`

        - `ip_address: optional string or null`

        - `user_agent: optional string or null`

      - `FederatedActor object`

        An external identity asserted by a trusted provider — a cloud-provider
        gateway or a customer-registered federation issuer — acting without an
        Anthropic-provisioned account or service account.

        - `type: optional "federated_actor"`

          default: federated_actor

        - `provider: Aws or Azure or Gcp or Oidc`

          - `Aws object`

            Asserting party: the AWS account the organization is bound to.

            - `type: optional "aws"`

              default: aws

            - `account_id: string`

            - `signed_principal: string`

              The AWS-signed ARN of the IAM principal that requested the token.

          - `Azure object`

            Asserting party: the Azure subscription the organization is bound to.

            - `type: optional "azure"`

              default: azure

            - `subscription_id: string`

          - `Gcp object`

            Asserting party: the GCP project the organization is bound to.

            - `type: optional "gcp"`

              default: gcp

            - `project_number: string`

          - `Oidc object`

            Asserting party: a customer-registered OIDC federation issuer.

            - `type: optional "oidc"`

              default: oidc

            - `issuer: optional string or null`

              The federation issuer's URL. Null when the presented credential failed verification.

        - `ip_address: optional string or null`

        - `subject: optional string or null`

          The provider's verified identifier for the caller; its form depends on the provider.

        - `user_agent: optional string or null`

      - `AttestedDeviceActor object`

        An attested mobile device authenticated via Apple App Attest.

        - `type: optional "attested_device_actor"`

          default: attested_device_actor

        - `external_client_id: string`

        - `kid_hash: string`

        - `ip_address: optional string or null`

        - `user_agent: optional string or null`

    - `new_owner_id: string`

      Tagged ID of the member who became the primary owner.

    - `previous_owner_id: string`

      Tagged ID of the member who was the primary owner before the transfer.

    - `id: optional string`

      Unique identifier for the activity e.g. 'activity_abcd1234'

    - `created_at: optional string`

      When this activity occurred.

      format: date-time

    - `organization_id: optional string or null`

      Organization ID this activity is associated with

    - `organization_uuid: optional string or null`

      Organization UUID where the activity occurred. Null when the activity is not tied to an organization (for example, login and logout events or calls to the Compliance API).

  - `ClaudeProjectArchived object`

    A Claude project was archived.

    - `type: optional "claude_project_archived"`

      default: claude_project_archived

    - `actor: APIActor or UserActor or UnauthenticatedUserActor or 9 more`

      - `APIActor object`

        - `type: optional "api_actor"`

          default: api_actor

        - `api_key_id: string`

        - `ip_address: string`

        - `user_agent: string`

      - `UserActor object`

        - `type: optional "user_actor"`

          default: user_actor

        - `email_address: string`

          format: email

        - `ip_address: string`

        - `user_agent: string`

        - `user_id: string`

      - `UnauthenticatedUserActor object`

        - `type: optional "unauthenticated_user_actor"`

          default: unauthenticated_user_actor

        - `ip_address: string`

        - `user_agent: string`

        - `unauthenticated_email_address: optional string or null`

          format: email

      - `AnthropicActor object`

        - `type: optional "anthropic_actor"`

          default: anthropic_actor

        - `email_address: optional string or null`

          format: email

      - `SystemActor object`

        Automated background processing performed by Anthropic systems, acting
        without a user or customer credential.

        - `type: optional "system_actor"`

          default: system_actor

        - `service: optional string or null`

          Name of the automated process that performed the action, when known.

      - `AgentActor object`

        An agent acting under its own identity rather than a user's.

        - `type: optional "agent_actor"`

          default: agent_actor

        - `agent_id: string`

          The agent's ID, such as "cagt_01HX...".

      - `AdminAPIKeyActor object`

        - `type: optional "admin_api_key_actor"`

          default: admin_api_key_actor

        - `admin_api_key_id: string`

        - `ip_address: string`

        - `user_agent: string`

      - `ServiceAccountActor object`

        - `type: optional "service_account_actor"`

          default: service_account_actor

        - `ip_address: string`

        - `service_account_id: string`

        - `user_agent: string`

      - `ScimDirectorySyncActor object`

        - `type: optional "scim_directory_sync_actor"`

          default: scim_directory_sync_actor

        - `directory_id: string`

        - `workos_event_id: string`

        - `idp_connection_type: optional string or null`

      - `FederatedIdentityActor object`

        A federated external workload authenticated via a verified OIDC token.

        Carries the verified issuer, subject, and audience claims from the
        presented JWT.

        - `type: optional "federated_identity_actor"`

          default: federated_identity_actor

        - `issuer: string`

        - `subject: string`

        - `audience: optional array of string`

        - `ip_address: optional string or null`

        - `user_agent: optional string or null`

      - `FederatedActor object`

        An external identity asserted by a trusted provider — a cloud-provider
        gateway or a customer-registered federation issuer — acting without an
        Anthropic-provisioned account or service account.

        - `type: optional "federated_actor"`

          default: federated_actor

        - `provider: Aws or Azure or Gcp or Oidc`

          - `Aws object`

            Asserting party: the AWS account the organization is bound to.

            - `type: optional "aws"`

              default: aws

            - `account_id: string`

            - `signed_principal: string`

              The AWS-signed ARN of the IAM principal that requested the token.

          - `Azure object`

            Asserting party: the Azure subscription the organization is bound to.

            - `type: optional "azure"`

              default: azure

            - `subscription_id: string`

          - `Gcp object`

            Asserting party: the GCP project the organization is bound to.

            - `type: optional "gcp"`

              default: gcp

            - `project_number: string`

          - `Oidc object`

            Asserting party: a customer-registered OIDC federation issuer.

            - `type: optional "oidc"`

              default: oidc

            - `issuer: optional string or null`

              The federation issuer's URL. Null when the presented credential failed verification.

        - `ip_address: optional string or null`

        - `subject: optional string or null`

          The provider's verified identifier for the caller; its form depends on the provider.

        - `user_agent: optional string or null`

      - `AttestedDeviceActor object`

        An attested mobile device authenticated via Apple App Attest.

        - `type: optional "attested_device_actor"`

          default: attested_device_actor

        - `external_client_id: string`

        - `kid_hash: string`

        - `ip_address: optional string or null`

        - `user_agent: optional string or null`

    - `claude_project_id: string`

      Tagged ID of the project that was archived, e.g. "claude_proj_01HX...".

    - `id: optional string`

      Unique identifier for the activity e.g. 'activity_abcd1234'

    - `created_at: optional string`

      When this activity occurred.

      format: date-time

    - `organization_id: optional string or null`

      Organization ID this activity is associated with

    - `organization_uuid: optional string or null`

      Organization UUID where the activity occurred. Null when the activity is not tied to an organization (for example, login and logout events or calls to the Compliance API).

  - `ClaudeProjectCreated object`

    A Claude project was created.

    - `type: optional "claude_project_created"`

      default: claude_project_created

    - `actor: APIActor or UserActor or UnauthenticatedUserActor or 9 more`

      - `APIActor object`

        - `type: optional "api_actor"`

          default: api_actor

        - `api_key_id: string`

        - `ip_address: string`

        - `user_agent: string`

      - `UserActor object`

        - `type: optional "user_actor"`

          default: user_actor

        - `email_address: string`

          format: email

        - `ip_address: string`

        - `user_agent: string`

        - `user_id: string`

      - `UnauthenticatedUserActor object`

        - `type: optional "unauthenticated_user_actor"`

          default: unauthenticated_user_actor

        - `ip_address: string`

        - `user_agent: string`

        - `unauthenticated_email_address: optional string or null`

          format: email

      - `AnthropicActor object`

        - `type: optional "anthropic_actor"`

          default: anthropic_actor

        - `email_address: optional string or null`

          format: email

      - `SystemActor object`

        Automated background processing performed by Anthropic systems, acting
        without a user or customer credential.

        - `type: optional "system_actor"`

          default: system_actor

        - `service: optional string or null`

          Name of the automated process that performed the action, when known.

      - `AgentActor object`

        An agent acting under its own identity rather than a user's.

        - `type: optional "agent_actor"`

          default: agent_actor

        - `agent_id: string`

          The agent's ID, such as "cagt_01HX...".

      - `AdminAPIKeyActor object`

        - `type: optional "admin_api_key_actor"`

          default: admin_api_key_actor

        - `admin_api_key_id: string`

        - `ip_address: string`

        - `user_agent: string`

      - `ServiceAccountActor object`

        - `type: optional "service_account_actor"`

          default: service_account_actor

        - `ip_address: string`

        - `service_account_id: string`

        - `user_agent: string`

      - `ScimDirectorySyncActor object`

        - `type: optional "scim_directory_sync_actor"`

          default: scim_directory_sync_actor

        - `directory_id: string`

        - `workos_event_id: string`

        - `idp_connection_type: optional string or null`

      - `FederatedIdentityActor object`

        A federated external workload authenticated via a verified OIDC token.

        Carries the verified issuer, subject, and audience claims from the
        presented JWT.

        - `type: optional "federated_identity_actor"`

          default: federated_identity_actor

        - `issuer: string`

        - `subject: string`

        - `audience: optional array of string`

        - `ip_address: optional string or null`

        - `user_agent: optional string or null`

      - `FederatedActor object`

        An external identity asserted by a trusted provider — a cloud-provider
        gateway or a customer-registered federation issuer — acting without an
        Anthropic-provisioned account or service account.

        - `type: optional "federated_actor"`

          default: federated_actor

        - `provider: Aws or Azure or Gcp or Oidc`

          - `Aws object`

            Asserting party: the AWS account the organization is bound to.

            - `type: optional "aws"`

              default: aws

            - `account_id: string`

            - `signed_principal: string`

              The AWS-signed ARN of the IAM principal that requested the token.

          - `Azure object`

            Asserting party: the Azure subscription the organization is bound to.

            - `type: optional "azure"`

              default: azure

            - `subscription_id: string`

          - `Gcp object`

            Asserting party: the GCP project the organization is bound to.

            - `type: optional "gcp"`

              default: gcp

            - `project_number: string`

          - `Oidc object`

            Asserting party: a customer-registered OIDC federation issuer.

            - `type: optional "oidc"`

              default: oidc

            - `issuer: optional string or null`

              The federation issuer's URL. Null when the presented credential failed verification.

        - `ip_address: optional string or null`

        - `subject: optional string or null`

          The provider's verified identifier for the caller; its form depends on the provider.

        - `user_agent: optional string or null`

      - `AttestedDeviceActor object`

        An attested mobile device authenticated via Apple App Attest.

        - `type: optional "attested_device_actor"`

          default: attested_device_actor

        - `external_client_id: string`

        - `kid_hash: string`

        - `ip_address: optional string or null`

        - `user_agent: optional string or null`

    - `claude_project_id: string`

      Tagged ID of the project that was created, e.g. "claude_proj_01HX...".

    - `id: optional string`

      Unique identifier for the activity e.g. 'activity_abcd1234'

    - `created_at: optional string`

      When this activity occurred.

      format: date-time

    - `organization_id: optional string or null`

      Organization ID this activity is associated with

    - `organization_uuid: optional string or null`

      Organization UUID where the activity occurred. Null when the activity is not tied to an organization (for example, login and logout events or calls to the Compliance API).

  - `ClaudeProjectDeleted object`

    A Claude project was deleted.

    - `type: optional "claude_project_deleted"`

      default: claude_project_deleted

    - `actor: APIActor or UserActor or UnauthenticatedUserActor or 9 more`

      - `APIActor object`

        - `type: optional "api_actor"`

          default: api_actor

        - `api_key_id: string`

        - `ip_address: string`

        - `user_agent: string`

      - `UserActor object`

        - `type: optional "user_actor"`

          default: user_actor

        - `email_address: string`

          format: email

        - `ip_address: string`

        - `user_agent: string`

        - `user_id: string`

      - `UnauthenticatedUserActor object`

        - `type: optional "unauthenticated_user_actor"`

          default: unauthenticated_user_actor

        - `ip_address: string`

        - `user_agent: string`

        - `unauthenticated_email_address: optional string or null`

          format: email

      - `AnthropicActor object`

        - `type: optional "anthropic_actor"`

          default: anthropic_actor

        - `email_address: optional string or null`

          format: email

      - `SystemActor object`

        Automated background processing performed by Anthropic systems, acting
        without a user or customer credential.

        - `type: optional "system_actor"`

          default: system_actor

        - `service: optional string or null`

          Name of the automated process that performed the action, when known.

      - `AgentActor object`

        An agent acting under its own identity rather than a user's.

        - `type: optional "agent_actor"`

          default: agent_actor

        - `agent_id: string`

          The agent's ID, such as "cagt_01HX...".

      - `AdminAPIKeyActor object`

        - `type: optional "admin_api_key_actor"`

          default: admin_api_key_actor

        - `admin_api_key_id: string`

        - `ip_address: string`

        - `user_agent: string`

      - `ServiceAccountActor object`

        - `type: optional "service_account_actor"`

          default: service_account_actor

        - `ip_address: string`

        - `service_account_id: string`

        - `user_agent: string`

      - `ScimDirectorySyncActor object`

        - `type: optional "scim_directory_sync_actor"`

          default: scim_directory_sync_actor

        - `directory_id: string`

        - `workos_event_id: string`

        - `idp_connection_type: optional string or null`

      - `FederatedIdentityActor object`

        A federated external workload authenticated via a verified OIDC token.

        Carries the verified issuer, subject, and audience claims from the
        presented JWT.

        - `type: optional "federated_identity_actor"`

          default: federated_identity_actor

        - `issuer: string`

        - `subject: string`

        - `audience: optional array of string`

        - `ip_address: optional string or null`

        - `user_agent: optional string or null`

      - `FederatedActor object`

        An external identity asserted by a trusted provider — a cloud-provider
        gateway or a customer-registered federation issuer — acting without an
        Anthropic-provisioned account or service account.

        - `type: optional "federated_actor"`

          default: federated_actor

        - `provider: Aws or Azure or Gcp or Oidc`

          - `Aws object`

            Asserting party: the AWS account the organization is bound to.

            - `type: optional "aws"`

              default: aws

            - `account_id: string`

            - `signed_principal: string`

              The AWS-signed ARN of the IAM principal that requested the token.

          - `Azure object`

            Asserting party: the Azure subscription the organization is bound to.

            - `type: optional "azure"`

              default: azure

            - `subscription_id: string`

          - `Gcp object`

            Asserting party: the GCP project the organization is bound to.

            - `type: optional "gcp"`

              default: gcp

            - `project_number: string`

          - `Oidc object`

            Asserting party: a customer-registered OIDC federation issuer.

            - `type: optional "oidc"`

              default: oidc

            - `issuer: optional string or null`

              The federation issuer's URL. Null when the presented credential failed verification.

        - `ip_address: optional string or null`

        - `subject: optional string or null`

          The provider's verified identifier for the caller; its form depends on the provider.

        - `user_agent: optional string or null`

      - `AttestedDeviceActor object`

        An attested mobile device authenticated via Apple App Attest.

        - `type: optional "attested_device_actor"`

          default: attested_device_actor

        - `external_client_id: string`

        - `kid_hash: string`

        - `ip_address: optional string or null`

        - `user_agent: optional string or null`

    - `claude_project_id: string`

      Tagged ID of the project that was deleted, e.g. "claude_proj_01HX...".

    - `id: optional string`

      Unique identifier for the activity e.g. 'activity_abcd1234'

    - `created_at: optional string`

      When this activity occurred.

      format: date-time

    - `organization_id: optional string or null`

      Organization ID this activity is associated with

    - `organization_uuid: optional string or null`

      Organization UUID where the activity occurred. Null when the activity is not tied to an organization (for example, login and logout events or calls to the Compliance API).

  - `ClaudeProjectDocumentAccessFailed object`

    An attempt to access a document in a Claude project failed.

    - `type: optional "claude_project_document_access_failed"`

      default: claude_project_document_access_failed

    - `actor: APIActor or UserActor or UnauthenticatedUserActor or 9 more`

      - `APIActor object`

        - `type: optional "api_actor"`

          default: api_actor

        - `api_key_id: string`

        - `ip_address: string`

        - `user_agent: string`

      - `UserActor object`

        - `type: optional "user_actor"`

          default: user_actor

        - `email_address: string`

          format: email

        - `ip_address: string`

        - `user_agent: string`

        - `user_id: string`

      - `UnauthenticatedUserActor object`

        - `type: optional "unauthenticated_user_actor"`

          default: unauthenticated_user_actor

        - `ip_address: string`

        - `user_agent: string`

        - `unauthenticated_email_address: optional string or null`

          format: email

      - `AnthropicActor object`

        - `type: optional "anthropic_actor"`

          default: anthropic_actor

        - `email_address: optional string or null`

          format: email

      - `SystemActor object`

        Automated background processing performed by Anthropic systems, acting
        without a user or customer credential.

        - `type: optional "system_actor"`

          default: system_actor

        - `service: optional string or null`

          Name of the automated process that performed the action, when known.

      - `AgentActor object`

        An agent acting under its own identity rather than a user's.

        - `type: optional "agent_actor"`

          default: agent_actor

        - `agent_id: string`

          The agent's ID, such as "cagt_01HX...".

      - `AdminAPIKeyActor object`

        - `type: optional "admin_api_key_actor"`

          default: admin_api_key_actor

        - `admin_api_key_id: string`

        - `ip_address: string`

        - `user_agent: string`

      - `ServiceAccountActor object`

        - `type: optional "service_account_actor"`

          default: service_account_actor

        - `ip_address: string`

        - `service_account_id: string`

        - `user_agent: string`

      - `ScimDirectorySyncActor object`

        - `type: optional "scim_directory_sync_actor"`

          default: scim_directory_sync_actor

        - `directory_id: string`

        - `workos_event_id: string`

        - `idp_connection_type: optional string or null`

      - `FederatedIdentityActor object`

        A federated external workload authenticated via a verified OIDC token.

        Carries the verified issuer, subject, and audience claims from the
        presented JWT.

        - `type: optional "federated_identity_actor"`

          default: federated_identity_actor

        - `issuer: string`

        - `subject: string`

        - `audience: optional array of string`

        - `ip_address: optional string or null`

        - `user_agent: optional string or null`

      - `FederatedActor object`

        An external identity asserted by a trusted provider — a cloud-provider
        gateway or a customer-registered federation issuer — acting without an
        Anthropic-provisioned account or service account.

        - `type: optional "federated_actor"`

          default: federated_actor

        - `provider: Aws or Azure or Gcp or Oidc`

          - `Aws object`

            Asserting party: the AWS account the organization is bound to.

            - `type: optional "aws"`

              default: aws

            - `account_id: string`

            - `signed_principal: string`

              The AWS-signed ARN of the IAM principal that requested the token.

          - `Azure object`

            Asserting party: the Azure subscription the organization is bound to.

            - `type: optional "azure"`

              default: azure

            - `subscription_id: string`

          - `Gcp object`

            Asserting party: the GCP project the organization is bound to.

            - `type: optional "gcp"`

              default: gcp

            - `project_number: string`

          - `Oidc object`

            Asserting party: a customer-registered OIDC federation issuer.

            - `type: optional "oidc"`

              default: oidc

            - `issuer: optional string or null`

              The federation issuer's URL. Null when the presented credential failed verification.

        - `ip_address: optional string or null`

        - `subject: optional string or null`

          The provider's verified identifier for the caller; its form depends on the provider.

        - `user_agent: optional string or null`

      - `AttestedDeviceActor object`

        An attested mobile device authenticated via Apple App Attest.

        - `type: optional "attested_device_actor"`

          default: attested_device_actor

        - `external_client_id: string`

        - `kid_hash: string`

        - `ip_address: optional string or null`

        - `user_agent: optional string or null`

    - `claude_project_id: string`

      Tagged ID of the project the request targeted, e.g. "claude_proj_01HX...".

    - `id: optional string`

      Unique identifier for the activity e.g. 'activity_abcd1234'

    - `claude_project_document_id: optional string or null`

      Tagged ID of the document the request tried to access, e.g. "claude_proj_doc_01HX...". Absent when the request did not carry a well-formed document identifier.

    - `created_at: optional string`

      When this activity occurred.

      format: date-time

    - `organization_id: optional string or null`

      Organization ID this activity is associated with

    - `organization_uuid: optional string or null`

      Organization UUID where the activity occurred. Null when the activity is not tied to an organization (for example, login and logout events or calls to the Compliance API).

    - `filename: optional string or null`

      **Deprecated**

      No longer populated. Where `claude_project_document_id` is present, resolve the name via the Compliance API project documents endpoint.

  - `ClaudeProjectDocumentBulkDeletionAuditTruncated object`

    A bulk request to delete documents from a Claude project failed with more documents requested than were individually recorded in the audit log.

    - `type: optional "claude_project_document_bulk_deletion_audit_truncated"`

      default: claude_project_document_bulk_deletion_audit_truncated

    - `actor: APIActor or UserActor or UnauthenticatedUserActor or 9 more`

      - `APIActor object`

        - `type: optional "api_actor"`

          default: api_actor

        - `api_key_id: string`

        - `ip_address: string`

        - `user_agent: string`

      - `UserActor object`

        - `type: optional "user_actor"`

          default: user_actor

        - `email_address: string`

          format: email

        - `ip_address: string`

        - `user_agent: string`

        - `user_id: string`

      - `UnauthenticatedUserActor object`

        - `type: optional "unauthenticated_user_actor"`

          default: unauthenticated_user_actor

        - `ip_address: string`

        - `user_agent: string`

        - `unauthenticated_email_address: optional string or null`

          format: email

      - `AnthropicActor object`

        - `type: optional "anthropic_actor"`

          default: anthropic_actor

        - `email_address: optional string or null`

          format: email

      - `SystemActor object`

        Automated background processing performed by Anthropic systems, acting
        without a user or customer credential.

        - `type: optional "system_actor"`

          default: system_actor

        - `service: optional string or null`

          Name of the automated process that performed the action, when known.

      - `AgentActor object`

        An agent acting under its own identity rather than a user's.

        - `type: optional "agent_actor"`

          default: agent_actor

        - `agent_id: string`

          The agent's ID, such as "cagt_01HX...".

      - `AdminAPIKeyActor object`

        - `type: optional "admin_api_key_actor"`

          default: admin_api_key_actor

        - `admin_api_key_id: string`

        - `ip_address: string`

        - `user_agent: string`

      - `ServiceAccountActor object`

        - `type: optional "service_account_actor"`

          default: service_account_actor

        - `ip_address: string`

        - `service_account_id: string`

        - `user_agent: string`

      - `ScimDirectorySyncActor object`

        - `type: optional "scim_directory_sync_actor"`

          default: scim_directory_sync_actor

        - `directory_id: string`

        - `workos_event_id: string`

        - `idp_connection_type: optional string or null`

      - `FederatedIdentityActor object`

        A federated external workload authenticated via a verified OIDC token.

        Carries the verified issuer, subject, and audience claims from the
        presented JWT.

        - `type: optional "federated_identity_actor"`

          default: federated_identity_actor

        - `issuer: string`

        - `subject: string`

        - `audience: optional array of string`

        - `ip_address: optional string or null`

        - `user_agent: optional string or null`

      - `FederatedActor object`

        An external identity asserted by a trusted provider — a cloud-provider
        gateway or a customer-registered federation issuer — acting without an
        Anthropic-provisioned account or service account.

        - `type: optional "federated_actor"`

          default: federated_actor

        - `provider: Aws or Azure or Gcp or Oidc`

          - `Aws object`

            Asserting party: the AWS account the organization is bound to.

            - `type: optional "aws"`

              default: aws

            - `account_id: string`

            - `signed_principal: string`

              The AWS-signed ARN of the IAM principal that requested the token.

          - `Azure object`

            Asserting party: the Azure subscription the organization is bound to.

            - `type: optional "azure"`

              default: azure

            - `subscription_id: string`

          - `Gcp object`

            Asserting party: the GCP project the organization is bound to.

            - `type: optional "gcp"`

              default: gcp

            - `project_number: string`

          - `Oidc object`

            Asserting party: a customer-registered OIDC federation issuer.

            - `type: optional "oidc"`

              default: oidc

            - `issuer: optional string or null`

              The federation issuer's URL. Null when the presented credential failed verification.

        - `ip_address: optional string or null`

        - `subject: optional string or null`

          The provider's verified identifier for the caller; its form depends on the provider.

        - `user_agent: optional string or null`

      - `AttestedDeviceActor object`

        An attested mobile device authenticated via Apple App Attest.

        - `type: optional "attested_device_actor"`

          default: attested_device_actor

        - `external_client_id: string`

        - `kid_hash: string`

        - `ip_address: optional string or null`

        - `user_agent: optional string or null`

    - `audited_count: number`

      Number of documents that received an individual audit record.

    - `claude_project_id: string`

      Tagged ID of the project the bulk deletion targeted, e.g. "claude_proj_01HX...".

    - `requested_count: number`

      Total number of documents the request asked to delete.

    - `id: optional string`

      Unique identifier for the activity e.g. 'activity_abcd1234'

    - `created_at: optional string`

      When this activity occurred.

      format: date-time

    - `organization_id: optional string or null`

      Organization ID this activity is associated with

    - `organization_uuid: optional string or null`

      Organization UUID where the activity occurred. Null when the activity is not tied to an organization (for example, login and logout events or calls to the Compliance API).

  - `ClaudeProjectDocumentDeleted object`

    A document was deleted from a Claude project.

    - `type: optional "claude_project_document_deleted"`

      default: claude_project_document_deleted

    - `actor: APIActor or UserActor or UnauthenticatedUserActor or 9 more`

      - `APIActor object`

        - `type: optional "api_actor"`

          default: api_actor

        - `api_key_id: string`

        - `ip_address: string`

        - `user_agent: string`

      - `UserActor object`

        - `type: optional "user_actor"`

          default: user_actor

        - `email_address: string`

          format: email

        - `ip_address: string`

        - `user_agent: string`

        - `user_id: string`

      - `UnauthenticatedUserActor object`

        - `type: optional "unauthenticated_user_actor"`

          default: unauthenticated_user_actor

        - `ip_address: string`

        - `user_agent: string`

        - `unauthenticated_email_address: optional string or null`

          format: email

      - `AnthropicActor object`

        - `type: optional "anthropic_actor"`

          default: anthropic_actor

        - `email_address: optional string or null`

          format: email

      - `SystemActor object`

        Automated background processing performed by Anthropic systems, acting
        without a user or customer credential.

        - `type: optional "system_actor"`

          default: system_actor

        - `service: optional string or null`

          Name of the automated process that performed the action, when known.

      - `AgentActor object`

        An agent acting under its own identity rather than a user's.

        - `type: optional "agent_actor"`

          default: agent_actor

        - `agent_id: string`

          The agent's ID, such as "cagt_01HX...".

      - `AdminAPIKeyActor object`

        - `type: optional "admin_api_key_actor"`

          default: admin_api_key_actor

        - `admin_api_key_id: string`

        - `ip_address: string`

        - `user_agent: string`

      - `ServiceAccountActor object`

        - `type: optional "service_account_actor"`

          default: service_account_actor

        - `ip_address: string`

        - `service_account_id: string`

        - `user_agent: string`

      - `ScimDirectorySyncActor object`

        - `type: optional "scim_directory_sync_actor"`

          default: scim_directory_sync_actor

        - `directory_id: string`

        - `workos_event_id: string`

        - `idp_connection_type: optional string or null`

      - `FederatedIdentityActor object`

        A federated external workload authenticated via a verified OIDC token.

        Carries the verified issuer, subject, and audience claims from the
        presented JWT.

        - `type: optional "federated_identity_actor"`

          default: federated_identity_actor

        - `issuer: string`

        - `subject: string`

        - `audience: optional array of string`

        - `ip_address: optional string or null`

        - `user_agent: optional string or null`

      - `FederatedActor object`

        An external identity asserted by a trusted provider — a cloud-provider
        gateway or a customer-registered federation issuer — acting without an
        Anthropic-provisioned account or service account.

        - `type: optional "federated_actor"`

          default: federated_actor

        - `provider: Aws or Azure or Gcp or Oidc`

          - `Aws object`

            Asserting party: the AWS account the organization is bound to.

            - `type: optional "aws"`

              default: aws

            - `account_id: string`

            - `signed_principal: string`

              The AWS-signed ARN of the IAM principal that requested the token.

          - `Azure object`

            Asserting party: the Azure subscription the organization is bound to.

            - `type: optional "azure"`

              default: azure

            - `subscription_id: string`

          - `Gcp object`

            Asserting party: the GCP project the organization is bound to.

            - `type: optional "gcp"`

              default: gcp

            - `project_number: string`

          - `Oidc object`

            Asserting party: a customer-registered OIDC federation issuer.

            - `type: optional "oidc"`

              default: oidc

            - `issuer: optional string or null`

              The federation issuer's URL. Null when the presented credential failed verification.

        - `ip_address: optional string or null`

        - `subject: optional string or null`

          The provider's verified identifier for the caller; its form depends on the provider.

        - `user_agent: optional string or null`

      - `AttestedDeviceActor object`

        An attested mobile device authenticated via Apple App Attest.

        - `type: optional "attested_device_actor"`

          default: attested_device_actor

        - `external_client_id: string`

        - `kid_hash: string`

        - `ip_address: optional string or null`

        - `user_agent: optional string or null`

    - `claude_project_document_id: string`

      Tagged ID of the document that was deleted, e.g. "claude_proj_doc_01HX...".

    - `claude_project_id: string`

      Tagged ID of the project the document was deleted from, e.g. "claude_proj_01HX...".

    - `id: optional string`

      Unique identifier for the activity e.g. 'activity_abcd1234'

    - `created_at: optional string`

      When this activity occurred.

      format: date-time

    - `organization_id: optional string or null`

      Organization ID this activity is associated with

    - `organization_uuid: optional string or null`

      Organization UUID where the activity occurred. Null when the activity is not tied to an organization (for example, login and logout events or calls to the Compliance API).

    - `filename: optional string or null`

      **Deprecated**

      No longer populated. The name can't be looked up once the document is deleted.

  - `ClaudeProjectDocumentDeletionFailed object`

    A request to delete a document from a Claude project failed.

    - `type: optional "claude_project_document_deletion_failed"`

      default: claude_project_document_deletion_failed

    - `actor: APIActor or UserActor or UnauthenticatedUserActor or 9 more`

      - `APIActor object`

        - `type: optional "api_actor"`

          default: api_actor

        - `api_key_id: string`

        - `ip_address: string`

        - `user_agent: string`

      - `UserActor object`

        - `type: optional "user_actor"`

          default: user_actor

        - `email_address: string`

          format: email

        - `ip_address: string`

        - `user_agent: string`

        - `user_id: string`

      - `UnauthenticatedUserActor object`

        - `type: optional "unauthenticated_user_actor"`

          default: unauthenticated_user_actor

        - `ip_address: string`

        - `user_agent: string`

        - `unauthenticated_email_address: optional string or null`

          format: email

      - `AnthropicActor object`

        - `type: optional "anthropic_actor"`

          default: anthropic_actor

        - `email_address: optional string or null`

          format: email

      - `SystemActor object`

        Automated background processing performed by Anthropic systems, acting
        without a user or customer credential.

        - `type: optional "system_actor"`

          default: system_actor

        - `service: optional string or null`

          Name of the automated process that performed the action, when known.

      - `AgentActor object`

        An agent acting under its own identity rather than a user's.

        - `type: optional "agent_actor"`

          default: agent_actor

        - `agent_id: string`

          The agent's ID, such as "cagt_01HX...".

      - `AdminAPIKeyActor object`

        - `type: optional "admin_api_key_actor"`

          default: admin_api_key_actor

        - `admin_api_key_id: string`

        - `ip_address: string`

        - `user_agent: string`

      - `ServiceAccountActor object`

        - `type: optional "service_account_actor"`

          default: service_account_actor

        - `ip_address: string`

        - `service_account_id: string`

        - `user_agent: string`

      - `ScimDirectorySyncActor object`

        - `type: optional "scim_directory_sync_actor"`

          default: scim_directory_sync_actor

        - `directory_id: string`

        - `workos_event_id: string`

        - `idp_connection_type: optional string or null`

      - `FederatedIdentityActor object`

        A federated external workload authenticated via a verified OIDC token.

        Carries the verified issuer, subject, and audience claims from the
        presented JWT.

        - `type: optional "federated_identity_actor"`

          default: federated_identity_actor

        - `issuer: string`

        - `subject: string`

        - `audience: optional array of string`

        - `ip_address: optional string or null`

        - `user_agent: optional string or null`

      - `FederatedActor object`

        An external identity asserted by a trusted provider — a cloud-provider
        gateway or a customer-registered federation issuer — acting without an
        Anthropic-provisioned account or service account.

        - `type: optional "federated_actor"`

          default: federated_actor

        - `provider: Aws or Azure or Gcp or Oidc`

          - `Aws object`

            Asserting party: the AWS account the organization is bound to.

            - `type: optional "aws"`

              default: aws

            - `account_id: string`

            - `signed_principal: string`

              The AWS-signed ARN of the IAM principal that requested the token.

          - `Azure object`

            Asserting party: the Azure subscription the organization is bound to.

            - `type: optional "azure"`

              default: azure

            - `subscription_id: string`

          - `Gcp object`

            Asserting party: the GCP project the organization is bound to.

            - `type: optional "gcp"`

              default: gcp

            - `project_number: string`

          - `Oidc object`

            Asserting party: a customer-registered OIDC federation issuer.

            - `type: optional "oidc"`

              default: oidc

            - `issuer: optional string or null`

              The federation issuer's URL. Null when the presented credential failed verification.

        - `ip_address: optional string or null`

        - `subject: optional string or null`

          The provider's verified identifier for the caller; its form depends on the provider.

        - `user_agent: optional string or null`

      - `AttestedDeviceActor object`

        An attested mobile device authenticated via Apple App Attest.

        - `type: optional "attested_device_actor"`

          default: attested_device_actor

        - `external_client_id: string`

        - `kid_hash: string`

        - `ip_address: optional string or null`

        - `user_agent: optional string or null`

    - `claude_project_id: string`

      Tagged ID of the project the deletion targeted, e.g. "claude_proj_01HX...".

    - `id: optional string`

      Unique identifier for the activity e.g. 'activity_abcd1234'

    - `claude_project_document_id: optional string or null`

      Tagged ID of the document the deletion targeted, e.g. "claude_proj_doc_01HX...".

    - `created_at: optional string`

      When this activity occurred.

      format: date-time

    - `filename: optional string or null`

      Name of the document, when known.

    - `organization_id: optional string or null`

      Organization ID this activity is associated with

    - `organization_uuid: optional string or null`

      Organization UUID where the activity occurred. Null when the activity is not tied to an organization (for example, login and logout events or calls to the Compliance API).

  - `ClaudeProjectDocumentUpdated object`

    The content of a document in a Claude project was replaced in place.

    - `type: optional "claude_project_document_updated"`

      default: claude_project_document_updated

    - `actor: APIActor or UserActor or UnauthenticatedUserActor or 9 more`

      - `APIActor object`

        - `type: optional "api_actor"`

          default: api_actor

        - `api_key_id: string`

        - `ip_address: string`

        - `user_agent: string`

      - `UserActor object`

        - `type: optional "user_actor"`

          default: user_actor

        - `email_address: string`

          format: email

        - `ip_address: string`

        - `user_agent: string`

        - `user_id: string`

      - `UnauthenticatedUserActor object`

        - `type: optional "unauthenticated_user_actor"`

          default: unauthenticated_user_actor

        - `ip_address: string`

        - `user_agent: string`

        - `unauthenticated_email_address: optional string or null`

          format: email

      - `AnthropicActor object`

        - `type: optional "anthropic_actor"`

          default: anthropic_actor

        - `email_address: optional string or null`

          format: email

      - `SystemActor object`

        Automated background processing performed by Anthropic systems, acting
        without a user or customer credential.

        - `type: optional "system_actor"`

          default: system_actor

        - `service: optional string or null`

          Name of the automated process that performed the action, when known.

      - `AgentActor object`

        An agent acting under its own identity rather than a user's.

        - `type: optional "agent_actor"`

          default: agent_actor

        - `agent_id: string`

          The agent's ID, such as "cagt_01HX...".

      - `AdminAPIKeyActor object`

        - `type: optional "admin_api_key_actor"`

          default: admin_api_key_actor

        - `admin_api_key_id: string`

        - `ip_address: string`

        - `user_agent: string`

      - `ServiceAccountActor object`

        - `type: optional "service_account_actor"`

          default: service_account_actor

        - `ip_address: string`

        - `service_account_id: string`

        - `user_agent: string`

      - `ScimDirectorySyncActor object`

        - `type: optional "scim_directory_sync_actor"`

          default: scim_directory_sync_actor

        - `directory_id: string`

        - `workos_event_id: string`

        - `idp_connection_type: optional string or null`

      - `FederatedIdentityActor object`

        A federated external workload authenticated via a verified OIDC token.

        Carries the verified issuer, subject, and audience claims from the
        presented JWT.

        - `type: optional "federated_identity_actor"`

          default: federated_identity_actor

        - `issuer: string`

        - `subject: string`

        - `audience: optional array of string`

        - `ip_address: optional string or null`

        - `user_agent: optional string or null`

      - `FederatedActor object`

        An external identity asserted by a trusted provider — a cloud-provider
        gateway or a customer-registered federation issuer — acting without an
        Anthropic-provisioned account or service account.

        - `type: optional "federated_actor"`

          default: federated_actor

        - `provider: Aws or Azure or Gcp or Oidc`

          - `Aws object`

            Asserting party: the AWS account the organization is bound to.

            - `type: optional "aws"`

              default: aws

            - `account_id: string`

            - `signed_principal: string`

              The AWS-signed ARN of the IAM principal that requested the token.

          - `Azure object`

            Asserting party: the Azure subscription the organization is bound to.

            - `type: optional "azure"`

              default: azure

            - `subscription_id: string`

          - `Gcp object`

            Asserting party: the GCP project the organization is bound to.

            - `type: optional "gcp"`

              default: gcp

            - `project_number: string`

          - `Oidc object`

            Asserting party: a customer-registered OIDC federation issuer.

            - `type: optional "oidc"`

              default: oidc

            - `issuer: optional string or null`

              The federation issuer's URL. Null when the presented credential failed verification.

        - `ip_address: optional string or null`

        - `subject: optional string or null`

          The provider's verified identifier for the caller; its form depends on the provider.

        - `user_agent: optional string or null`

      - `AttestedDeviceActor object`

        An attested mobile device authenticated via Apple App Attest.

        - `type: optional "attested_device_actor"`

          default: attested_device_actor

        - `external_client_id: string`

        - `kid_hash: string`

        - `ip_address: optional string or null`

        - `user_agent: optional string or null`

    - `claude_project_document_id: string`

      Tagged ID of the document whose content was replaced, e.g. "claude_proj_doc_01HX...".

    - `claude_project_id: string`

      Tagged ID of the project containing the document, e.g. "claude_proj_01HX...".

    - `id: optional string`

      Unique identifier for the activity e.g. 'activity_abcd1234'

    - `created_at: optional string`

      When this activity occurred.

      format: date-time

    - `inference_hooks_not_checked_reason: optional "circuit_breaker_tripped" or "failed_open" or "unspecified" or null`

      Why the new content was stored with no verdict from the Inference hooks endpoint. Absent when the content was checked. Absence does not prove that a check ran. The field is also absent in shadow mode, when the Inference hooks rollout percentage left the content out, where no check applies to this upload, and on records from before this field existed.

      - `"circuit_breaker_tripped"`

      - `"failed_open"`

      - `"unspecified"`

    - `organization_id: optional string or null`

      Organization ID this activity is associated with

    - `organization_uuid: optional string or null`

      Organization UUID where the activity occurred. Null when the activity is not tied to an organization (for example, login and logout events or calls to the Compliance API).

    - `filename: optional string or null`

      **Deprecated**

      No longer populated: the feed carries the object id; resolve the name via the Compliance API.

  - `ClaudeProjectDocumentUploaded object`

    A document was uploaded to a Claude project.

    - `type: optional "claude_project_document_uploaded"`

      default: claude_project_document_uploaded

    - `actor: APIActor or UserActor or UnauthenticatedUserActor or 9 more`

      - `APIActor object`

        - `type: optional "api_actor"`

          default: api_actor

        - `api_key_id: string`

        - `ip_address: string`

        - `user_agent: string`

      - `UserActor object`

        - `type: optional "user_actor"`

          default: user_actor

        - `email_address: string`

          format: email

        - `ip_address: string`

        - `user_agent: string`

        - `user_id: string`

      - `UnauthenticatedUserActor object`

        - `type: optional "unauthenticated_user_actor"`

          default: unauthenticated_user_actor

        - `ip_address: string`

        - `user_agent: string`

        - `unauthenticated_email_address: optional string or null`

          format: email

      - `AnthropicActor object`

        - `type: optional "anthropic_actor"`

          default: anthropic_actor

        - `email_address: optional string or null`

          format: email

      - `SystemActor object`

        Automated background processing performed by Anthropic systems, acting
        without a user or customer credential.

        - `type: optional "system_actor"`

          default: system_actor

        - `service: optional string or null`

          Name of the automated process that performed the action, when known.

      - `AgentActor object`

        An agent acting under its own identity rather than a user's.

        - `type: optional "agent_actor"`

          default: agent_actor

        - `agent_id: string`

          The agent's ID, such as "cagt_01HX...".

      - `AdminAPIKeyActor object`

        - `type: optional "admin_api_key_actor"`

          default: admin_api_key_actor

        - `admin_api_key_id: string`

        - `ip_address: string`

        - `user_agent: string`

      - `ServiceAccountActor object`

        - `type: optional "service_account_actor"`

          default: service_account_actor

        - `ip_address: string`

        - `service_account_id: string`

        - `user_agent: string`

      - `ScimDirectorySyncActor object`

        - `type: optional "scim_directory_sync_actor"`

          default: scim_directory_sync_actor

        - `directory_id: string`

        - `workos_event_id: string`

        - `idp_connection_type: optional string or null`

      - `FederatedIdentityActor object`

        A federated external workload authenticated via a verified OIDC token.

        Carries the verified issuer, subject, and audience claims from the
        presented JWT.

        - `type: optional "federated_identity_actor"`

          default: federated_identity_actor

        - `issuer: string`

        - `subject: string`

        - `audience: optional array of string`

        - `ip_address: optional string or null`

        - `user_agent: optional string or null`

      - `FederatedActor object`

        An external identity asserted by a trusted provider — a cloud-provider
        gateway or a customer-registered federation issuer — acting without an
        Anthropic-provisioned account or service account.

        - `type: optional "federated_actor"`

          default: federated_actor

        - `provider: Aws or Azure or Gcp or Oidc`

          - `Aws object`

            Asserting party: the AWS account the organization is bound to.

            - `type: optional "aws"`

              default: aws

            - `account_id: string`

            - `signed_principal: string`

              The AWS-signed ARN of the IAM principal that requested the token.

          - `Azure object`

            Asserting party: the Azure subscription the organization is bound to.

            - `type: optional "azure"`

              default: azure

            - `subscription_id: string`

          - `Gcp object`

            Asserting party: the GCP project the organization is bound to.

            - `type: optional "gcp"`

              default: gcp

            - `project_number: string`

          - `Oidc object`

            Asserting party: a customer-registered OIDC federation issuer.

            - `type: optional "oidc"`

              default: oidc

            - `issuer: optional string or null`

              The federation issuer's URL. Null when the presented credential failed verification.

        - `ip_address: optional string or null`

        - `subject: optional string or null`

          The provider's verified identifier for the caller; its form depends on the provider.

        - `user_agent: optional string or null`

      - `AttestedDeviceActor object`

        An attested mobile device authenticated via Apple App Attest.

        - `type: optional "attested_device_actor"`

          default: attested_device_actor

        - `external_client_id: string`

        - `kid_hash: string`

        - `ip_address: optional string or null`

        - `user_agent: optional string or null`

    - `claude_project_document_id: string`

      Tagged ID of the document that was uploaded, e.g. "claude_proj_doc_01HX...".

    - `claude_project_id: string`

      Tagged ID of the project the document was uploaded to, e.g. "claude_proj_01HX...".

    - `id: optional string`

      Unique identifier for the activity e.g. 'activity_abcd1234'

    - `created_at: optional string`

      When this activity occurred.

      format: date-time

    - `inference_hooks_not_checked_reason: optional "circuit_breaker_tripped" or "failed_open" or "unspecified" or null`

      Why this document was stored with no verdict from the Inference hooks endpoint. Absent when the document was checked. Absence does not prove that a check ran. The field is also absent in shadow mode, when the Inference hooks rollout percentage left the document out, where no check applies to this upload, and on records from before this field existed.

      - `"circuit_breaker_tripped"`

      - `"failed_open"`

      - `"unspecified"`

    - `organization_id: optional string or null`

      Organization ID this activity is associated with

    - `organization_uuid: optional string or null`

      Organization UUID where the activity occurred. Null when the activity is not tied to an organization (for example, login and logout events or calls to the Compliance API).

    - `purview_sensitivity_labels: optional Found or NotApplicable or Unreadable or NotChecked or null`

      The Microsoft Purview sensitivity labels of the file that the document's text was extracted from. Null or absent when no answer was recorded, for example because Anthropic had not enabled this field for the organization, or because the document was saved from text alone, without its file. An absent value does not show that the field was off. Only `found` with an empty `labels` means that no label was found in the file. `found` alone does not mean that there was one, so a rule that looks for labeled files must test the entries of `labels` and not only `type`. Treat a `type` that you do not recognize as an answer that is not known. The values come from unsigned text inside the file, so they are a signal to alert on and not proof of how the file is classified. They are not encrypted with the organization's customer-managed key, if it has one.

      - `Found object`

        The file's labels were read. If `labels` is empty, every place where a file of this type can store a label was read, and the file has no label other than ones marked disabled or removed.

        - `type: optional "found"`

          default: found

        - `labels: optional array of object`

          The labels that the file applies, in no particular order: at most 16, and no two with the same `label_id` and `entra_tenant_id`. If there is at least one, others may exist, because part of the file could not be read, the file names more than 16, or an ID in it is not a GUID.

          - `label_id: string`

            ID of the label in Microsoft Purview, a lowercase GUID.

          - `entra_tenant_id: optional string or null`

            Directory (tenant) ID of the Microsoft Entra tenant that the label belongs to, a lowercase GUID. Null or absent when the file does not name exactly one tenant for the label, or names something that is not a GUID.

          - `has_protection: optional boolean or null`

            Whether the file says that the label encrypts it. Null or absent when the file does not say.

          - `label_name: optional string or null`

            The name that the file gives the label, at most 256 characters. Returned only in file metadata and on the files of chat messages, not in the Activity Feed. It can differ from the label's display name in Microsoft Purview, so use `label_id` to look that up. Null or absent when no name was recorded, for example because the file stores no usable name or was uploaded before Anthropic began recording names.

          - `set_at: optional string or null`

            When the file says the label was applied, in UTC and whole seconds. Null or absent when it gives no time that can be read.

            format: date-time

      - `NotApplicable object`

        Labels are not read from files of this type, whether or not such a file could hold one.

        - `type: optional "not_applicable"`

          default: not_applicable

      - `Unreadable object`

        No label could be read because of the file itself, for example because it is damaged or in an older Office format such as .doc.

        - `type: optional "unreadable"`

          default: unreadable

      - `NotChecked object`

        The read was not made or not completed for a reason that has nothing to do with the file's content, such as a timeout.

        - `type: optional "not_checked"`

          default: not_checked

    - `filename: optional string or null`

      **Deprecated**

      No longer populated: the feed carries the object id; resolve the name via the Compliance API.

  - `ClaudeProjectDocumentViewed object`

    A document in a Claude project was viewed.

    - `type: optional "claude_project_document_viewed"`

      default: claude_project_document_viewed

    - `actor: APIActor or UserActor or UnauthenticatedUserActor or 9 more`

      - `APIActor object`

        - `type: optional "api_actor"`

          default: api_actor

        - `api_key_id: string`

        - `ip_address: string`

        - `user_agent: string`

      - `UserActor object`

        - `type: optional "user_actor"`

          default: user_actor

        - `email_address: string`

          format: email

        - `ip_address: string`

        - `user_agent: string`

        - `user_id: string`

      - `UnauthenticatedUserActor object`

        - `type: optional "unauthenticated_user_actor"`

          default: unauthenticated_user_actor

        - `ip_address: string`

        - `user_agent: string`

        - `unauthenticated_email_address: optional string or null`

          format: email

      - `AnthropicActor object`

        - `type: optional "anthropic_actor"`

          default: anthropic_actor

        - `email_address: optional string or null`

          format: email

      - `SystemActor object`

        Automated background processing performed by Anthropic systems, acting
        without a user or customer credential.

        - `type: optional "system_actor"`

          default: system_actor

        - `service: optional string or null`

          Name of the automated process that performed the action, when known.

      - `AgentActor object`

        An agent acting under its own identity rather than a user's.

        - `type: optional "agent_actor"`

          default: agent_actor

        - `agent_id: string`

          The agent's ID, such as "cagt_01HX...".

      - `AdminAPIKeyActor object`

        - `type: optional "admin_api_key_actor"`

          default: admin_api_key_actor

        - `admin_api_key_id: string`

        - `ip_address: string`

        - `user_agent: string`

      - `ServiceAccountActor object`

        - `type: optional "service_account_actor"`

          default: service_account_actor

        - `ip_address: string`

        - `service_account_id: string`

        - `user_agent: string`

      - `ScimDirectorySyncActor object`

        - `type: optional "scim_directory_sync_actor"`

          default: scim_directory_sync_actor

        - `directory_id: string`

        - `workos_event_id: string`

        - `idp_connection_type: optional string or null`

      - `FederatedIdentityActor object`

        A federated external workload authenticated via a verified OIDC token.

        Carries the verified issuer, subject, and audience claims from the
        presented JWT.

        - `type: optional "federated_identity_actor"`

          default: federated_identity_actor

        - `issuer: string`

        - `subject: string`

        - `audience: optional array of string`

        - `ip_address: optional string or null`

        - `user_agent: optional string or null`

      - `FederatedActor object`

        An external identity asserted by a trusted provider — a cloud-provider
        gateway or a customer-registered federation issuer — acting without an
        Anthropic-provisioned account or service account.

        - `type: optional "federated_actor"`

          default: federated_actor

        - `provider: Aws or Azure or Gcp or Oidc`

          - `Aws object`

            Asserting party: the AWS account the organization is bound to.

            - `type: optional "aws"`

              default: aws

            - `account_id: string`

            - `signed_principal: string`

              The AWS-signed ARN of the IAM principal that requested the token.

          - `Azure object`

            Asserting party: the Azure subscription the organization is bound to.

            - `type: optional "azure"`

              default: azure

            - `subscription_id: string`

          - `Gcp object`

            Asserting party: the GCP project the organization is bound to.

            - `type: optional "gcp"`

              default: gcp

            - `project_number: string`

          - `Oidc object`

            Asserting party: a customer-registered OIDC federation issuer.

            - `type: optional "oidc"`

              default: oidc

            - `issuer: optional string or null`

              The federation issuer's URL. Null when the presented credential failed verification.

        - `ip_address: optional string or null`

        - `subject: optional string or null`

          The provider's verified identifier for the caller; its form depends on the provider.

        - `user_agent: optional string or null`

      - `AttestedDeviceActor object`

        An attested mobile device authenticated via Apple App Attest.

        - `type: optional "attested_device_actor"`

          default: attested_device_actor

        - `external_client_id: string`

        - `kid_hash: string`

        - `ip_address: optional string or null`

        - `user_agent: optional string or null`

    - `claude_project_document_id: string`

      Tagged ID of the document that was viewed, e.g. "claude_proj_doc_01HX...".

    - `claude_project_id: string`

      Tagged ID of the project containing the document, e.g. "claude_proj_01HX...".

    - `id: optional string`

      Unique identifier for the activity e.g. 'activity_abcd1234'

    - `created_at: optional string`

      When this activity occurred.

      format: date-time

    - `organization_id: optional string or null`

      Organization ID this activity is associated with

    - `organization_uuid: optional string or null`

      Organization UUID where the activity occurred. Null when the activity is not tied to an organization (for example, login and logout events or calls to the Compliance API).

    - `filename: optional string or null`

      **Deprecated**

      No longer populated: the feed carries the object id; resolve the name via the Compliance API.

  - `ClaudeProjectFileAccessFailed object`

    An attempt to access a file in a Claude project failed.

    - `type: optional "claude_project_file_access_failed"`

      default: claude_project_file_access_failed

    - `actor: APIActor or UserActor or UnauthenticatedUserActor or 9 more`

      - `APIActor object`

        - `type: optional "api_actor"`

          default: api_actor

        - `api_key_id: string`

        - `ip_address: string`

        - `user_agent: string`

      - `UserActor object`

        - `type: optional "user_actor"`

          default: user_actor

        - `email_address: string`

          format: email

        - `ip_address: string`

        - `user_agent: string`

        - `user_id: string`

      - `UnauthenticatedUserActor object`

        - `type: optional "unauthenticated_user_actor"`

          default: unauthenticated_user_actor

        - `ip_address: string`

        - `user_agent: string`

        - `unauthenticated_email_address: optional string or null`

          format: email

      - `AnthropicActor object`

        - `type: optional "anthropic_actor"`

          default: anthropic_actor

        - `email_address: optional string or null`

          format: email

      - `SystemActor object`

        Automated background processing performed by Anthropic systems, acting
        without a user or customer credential.

        - `type: optional "system_actor"`

          default: system_actor

        - `service: optional string or null`

          Name of the automated process that performed the action, when known.

      - `AgentActor object`

        An agent acting under its own identity rather than a user's.

        - `type: optional "agent_actor"`

          default: agent_actor

        - `agent_id: string`

          The agent's ID, such as "cagt_01HX...".

      - `AdminAPIKeyActor object`

        - `type: optional "admin_api_key_actor"`

          default: admin_api_key_actor

        - `admin_api_key_id: string`

        - `ip_address: string`

        - `user_agent: string`

      - `ServiceAccountActor object`

        - `type: optional "service_account_actor"`

          default: service_account_actor

        - `ip_address: string`

        - `service_account_id: string`

        - `user_agent: string`

      - `ScimDirectorySyncActor object`

        - `type: optional "scim_directory_sync_actor"`

          default: scim_directory_sync_actor

        - `directory_id: string`

        - `workos_event_id: string`

        - `idp_connection_type: optional string or null`

      - `FederatedIdentityActor object`

        A federated external workload authenticated via a verified OIDC token.

        Carries the verified issuer, subject, and audience claims from the
        presented JWT.

        - `type: optional "federated_identity_actor"`

          default: federated_identity_actor

        - `issuer: string`

        - `subject: string`

        - `audience: optional array of string`

        - `ip_address: optional string or null`

        - `user_agent: optional string or null`

      - `FederatedActor object`

        An external identity asserted by a trusted provider — a cloud-provider
        gateway or a customer-registered federation issuer — acting without an
        Anthropic-provisioned account or service account.

        - `type: optional "federated_actor"`

          default: federated_actor

        - `provider: Aws or Azure or Gcp or Oidc`

          - `Aws object`

            Asserting party: the AWS account the organization is bound to.

            - `type: optional "aws"`

              default: aws

            - `account_id: string`

            - `signed_principal: string`

              The AWS-signed ARN of the IAM principal that requested the token.

          - `Azure object`

            Asserting party: the Azure subscription the organization is bound to.

            - `type: optional "azure"`

              default: azure

            - `subscription_id: string`

          - `Gcp object`

            Asserting party: the GCP project the organization is bound to.

            - `type: optional "gcp"`

              default: gcp

            - `project_number: string`

          - `Oidc object`

            Asserting party: a customer-registered OIDC federation issuer.

            - `type: optional "oidc"`

              default: oidc

            - `issuer: optional string or null`

              The federation issuer's URL. Null when the presented credential failed verification.

        - `ip_address: optional string or null`

        - `subject: optional string or null`

          The provider's verified identifier for the caller; its form depends on the provider.

        - `user_agent: optional string or null`

      - `AttestedDeviceActor object`

        An attested mobile device authenticated via Apple App Attest.

        - `type: optional "attested_device_actor"`

          default: attested_device_actor

        - `external_client_id: string`

        - `kid_hash: string`

        - `ip_address: optional string or null`

        - `user_agent: optional string or null`

    - `claude_file_id: string`

      Tagged ID of the file the request tried to access, e.g. "claude_file_01HX...".

    - `claude_project_id: string`

      Tagged ID of the project the request targeted, e.g. "claude_proj_01HX...".

    - `id: optional string`

      Unique identifier for the activity e.g. 'activity_abcd1234'

    - `created_at: optional string`

      When this activity occurred.

      format: date-time

    - `organization_id: optional string or null`

      Organization ID this activity is associated with

    - `organization_uuid: optional string or null`

      Organization UUID where the activity occurred. Null when the activity is not tied to an organization (for example, login and logout events or calls to the Compliance API).

  - `ClaudeProjectFileBulkDeletionAuditTruncated object`

    A bulk request to delete files from a Claude project failed with more files requested than were individually recorded in the audit log.

    - `type: optional "claude_project_file_bulk_deletion_audit_truncated"`

      default: claude_project_file_bulk_deletion_audit_truncated

    - `actor: APIActor or UserActor or UnauthenticatedUserActor or 9 more`

      - `APIActor object`

        - `type: optional "api_actor"`

          default: api_actor

        - `api_key_id: string`

        - `ip_address: string`

        - `user_agent: string`

      - `UserActor object`

        - `type: optional "user_actor"`

          default: user_actor

        - `email_address: string`

          format: email

        - `ip_address: string`

        - `user_agent: string`

        - `user_id: string`

      - `UnauthenticatedUserActor object`

        - `type: optional "unauthenticated_user_actor"`

          default: unauthenticated_user_actor

        - `ip_address: string`

        - `user_agent: string`

        - `unauthenticated_email_address: optional string or null`

          format: email

      - `AnthropicActor object`

        - `type: optional "anthropic_actor"`

          default: anthropic_actor

        - `email_address: optional string or null`

          format: email

      - `SystemActor object`

        Automated background processing performed by Anthropic systems, acting
        without a user or customer credential.

        - `type: optional "system_actor"`

          default: system_actor

        - `service: optional string or null`

          Name of the automated process that performed the action, when known.

      - `AgentActor object`

        An agent acting under its own identity rather than a user's.

        - `type: optional "agent_actor"`

          default: agent_actor

        - `agent_id: string`

          The agent's ID, such as "cagt_01HX...".

      - `AdminAPIKeyActor object`

        - `type: optional "admin_api_key_actor"`

          default: admin_api_key_actor

        - `admin_api_key_id: string`

        - `ip_address: string`

        - `user_agent: string`

      - `ServiceAccountActor object`

        - `type: optional "service_account_actor"`

          default: service_account_actor

        - `ip_address: string`

        - `service_account_id: string`

        - `user_agent: string`

      - `ScimDirectorySyncActor object`

        - `type: optional "scim_directory_sync_actor"`

          default: scim_directory_sync_actor

        - `directory_id: string`

        - `workos_event_id: string`

        - `idp_connection_type: optional string or null`

      - `FederatedIdentityActor object`

        A federated external workload authenticated via a verified OIDC token.

        Carries the verified issuer, subject, and audience claims from the
        presented JWT.

        - `type: optional "federated_identity_actor"`

          default: federated_identity_actor

        - `issuer: string`

        - `subject: string`

        - `audience: optional array of string`

        - `ip_address: optional string or null`

        - `user_agent: optional string or null`

      - `FederatedActor object`

        An external identity asserted by a trusted provider — a cloud-provider
        gateway or a customer-registered federation issuer — acting without an
        Anthropic-provisioned account or service account.

        - `type: optional "federated_actor"`

          default: federated_actor

        - `provider: Aws or Azure or Gcp or Oidc`

          - `Aws object`

            Asserting party: the AWS account the organization is bound to.

            - `type: optional "aws"`

              default: aws

            - `account_id: string`

            - `signed_principal: string`

              The AWS-signed ARN of the IAM principal that requested the token.

          - `Azure object`

            Asserting party: the Azure subscription the organization is bound to.

            - `type: optional "azure"`

              default: azure

            - `subscription_id: string`

          - `Gcp object`

            Asserting party: the GCP project the organization is bound to.

            - `type: optional "gcp"`

              default: gcp

            - `project_number: string`

          - `Oidc object`

            Asserting party: a customer-registered OIDC federation issuer.

            - `type: optional "oidc"`

              default: oidc

            - `issuer: optional string or null`

              The federation issuer's URL. Null when the presented credential failed verification.

        - `ip_address: optional string or null`

        - `subject: optional string or null`

          The provider's verified identifier for the caller; its form depends on the provider.

        - `user_agent: optional string or null`

      - `AttestedDeviceActor object`

        An attested mobile device authenticated via Apple App Attest.

        - `type: optional "attested_device_actor"`

          default: attested_device_actor

        - `external_client_id: string`

        - `kid_hash: string`

        - `ip_address: optional string or null`

        - `user_agent: optional string or null`

    - `audited_count: number`

      Number of files that received an individual audit record.

    - `claude_project_id: string`

      Tagged ID of the project the bulk deletion targeted, e.g. "claude_proj_01HX...".

    - `requested_count: number`

      Total number of files the request asked to delete.

    - `id: optional string`

      Unique identifier for the activity e.g. 'activity_abcd1234'

    - `created_at: optional string`

      When this activity occurred.

      format: date-time

    - `organization_id: optional string or null`

      Organization ID this activity is associated with

    - `organization_uuid: optional string or null`

      Organization UUID where the activity occurred. Null when the activity is not tied to an organization (for example, login and logout events or calls to the Compliance API).

  - `ClaudeProjectFileDeleted object`

    A file was deleted from a Claude project.

    - `type: optional "claude_project_file_deleted"`

      default: claude_project_file_deleted

    - `actor: APIActor or UserActor or UnauthenticatedUserActor or 9 more`

      - `APIActor object`

        - `type: optional "api_actor"`

          default: api_actor

        - `api_key_id: string`

        - `ip_address: string`

        - `user_agent: string`

      - `UserActor object`

        - `type: optional "user_actor"`

          default: user_actor

        - `email_address: string`

          format: email

        - `ip_address: string`

        - `user_agent: string`

        - `user_id: string`

      - `UnauthenticatedUserActor object`

        - `type: optional "unauthenticated_user_actor"`

          default: unauthenticated_user_actor

        - `ip_address: string`

        - `user_agent: string`

        - `unauthenticated_email_address: optional string or null`

          format: email

      - `AnthropicActor object`

        - `type: optional "anthropic_actor"`

          default: anthropic_actor

        - `email_address: optional string or null`

          format: email

      - `SystemActor object`

        Automated background processing performed by Anthropic systems, acting
        without a user or customer credential.

        - `type: optional "system_actor"`

          default: system_actor

        - `service: optional string or null`

          Name of the automated process that performed the action, when known.

      - `AgentActor object`

        An agent acting under its own identity rather than a user's.

        - `type: optional "agent_actor"`

          default: agent_actor

        - `agent_id: string`

          The agent's ID, such as "cagt_01HX...".

      - `AdminAPIKeyActor object`

        - `type: optional "admin_api_key_actor"`

          default: admin_api_key_actor

        - `admin_api_key_id: string`

        - `ip_address: string`

        - `user_agent: string`

      - `ServiceAccountActor object`

        - `type: optional "service_account_actor"`

          default: service_account_actor

        - `ip_address: string`

        - `service_account_id: string`

        - `user_agent: string`

      - `ScimDirectorySyncActor object`

        - `type: optional "scim_directory_sync_actor"`

          default: scim_directory_sync_actor

        - `directory_id: string`

        - `workos_event_id: string`

        - `idp_connection_type: optional string or null`

      - `FederatedIdentityActor object`

        A federated external workload authenticated via a verified OIDC token.

        Carries the verified issuer, subject, and audience claims from the
        presented JWT.

        - `type: optional "federated_identity_actor"`

          default: federated_identity_actor

        - `issuer: string`

        - `subject: string`

        - `audience: optional array of string`

        - `ip_address: optional string or null`

        - `user_agent: optional string or null`

      - `FederatedActor object`

        An external identity asserted by a trusted provider — a cloud-provider
        gateway or a customer-registered federation issuer — acting without an
        Anthropic-provisioned account or service account.

        - `type: optional "federated_actor"`

          default: federated_actor

        - `provider: Aws or Azure or Gcp or Oidc`

          - `Aws object`

            Asserting party: the AWS account the organization is bound to.

            - `type: optional "aws"`

              default: aws

            - `account_id: string`

            - `signed_principal: string`

              The AWS-signed ARN of the IAM principal that requested the token.

          - `Azure object`

            Asserting party: the Azure subscription the organization is bound to.

            - `type: optional "azure"`

              default: azure

            - `subscription_id: string`

          - `Gcp object`

            Asserting party: the GCP project the organization is bound to.

            - `type: optional "gcp"`

              default: gcp

            - `project_number: string`

          - `Oidc object`

            Asserting party: a customer-registered OIDC federation issuer.

            - `type: optional "oidc"`

              default: oidc

            - `issuer: optional string or null`

              The federation issuer's URL. Null when the presented credential failed verification.

        - `ip_address: optional string or null`

        - `subject: optional string or null`

          The provider's verified identifier for the caller; its form depends on the provider.

        - `user_agent: optional string or null`

      - `AttestedDeviceActor object`

        An attested mobile device authenticated via Apple App Attest.

        - `type: optional "attested_device_actor"`

          default: attested_device_actor

        - `external_client_id: string`

        - `kid_hash: string`

        - `ip_address: optional string or null`

        - `user_agent: optional string or null`

    - `claude_file_id: string`

      Tagged ID of the file that was deleted, e.g. "claude_file_01HX...".

    - `claude_project_id: string`

      Tagged ID of the project the file was deleted from, e.g. "claude_proj_01HX...".

    - `id: optional string`

      Unique identifier for the activity e.g. 'activity_abcd1234'

    - `created_at: optional string`

      When this activity occurred.

      format: date-time

    - `organization_id: optional string or null`

      Organization ID this activity is associated with

    - `organization_uuid: optional string or null`

      Organization UUID where the activity occurred. Null when the activity is not tied to an organization (for example, login and logout events or calls to the Compliance API).

  - `ClaudeProjectFileDeletionFailed object`

    A request to delete a file from a Claude project failed.

    - `type: optional "claude_project_file_deletion_failed"`

      default: claude_project_file_deletion_failed

    - `actor: APIActor or UserActor or UnauthenticatedUserActor or 9 more`

      - `APIActor object`

        - `type: optional "api_actor"`

          default: api_actor

        - `api_key_id: string`

        - `ip_address: string`

        - `user_agent: string`

      - `UserActor object`

        - `type: optional "user_actor"`

          default: user_actor

        - `email_address: string`

          format: email

        - `ip_address: string`

        - `user_agent: string`

        - `user_id: string`

      - `UnauthenticatedUserActor object`

        - `type: optional "unauthenticated_user_actor"`

          default: unauthenticated_user_actor

        - `ip_address: string`

        - `user_agent: string`

        - `unauthenticated_email_address: optional string or null`

          format: email

      - `AnthropicActor object`

        - `type: optional "anthropic_actor"`

          default: anthropic_actor

        - `email_address: optional string or null`

          format: email

      - `SystemActor object`

        Automated background processing performed by Anthropic systems, acting
        without a user or customer credential.

        - `type: optional "system_actor"`

          default: system_actor

        - `service: optional string or null`

          Name of the automated process that performed the action, when known.

      - `AgentActor object`

        An agent acting under its own identity rather than a user's.

        - `type: optional "agent_actor"`

          default: agent_actor

        - `agent_id: string`

          The agent's ID, such as "cagt_01HX...".

      - `AdminAPIKeyActor object`

        - `type: optional "admin_api_key_actor"`

          default: admin_api_key_actor

        - `admin_api_key_id: string`

        - `ip_address: string`

        - `user_agent: string`

      - `ServiceAccountActor object`

        - `type: optional "service_account_actor"`

          default: service_account_actor

        - `ip_address: string`

        - `service_account_id: string`

        - `user_agent: string`

      - `ScimDirectorySyncActor object`

        - `type: optional "scim_directory_sync_actor"`

          default: scim_directory_sync_actor

        - `directory_id: string`

        - `workos_event_id: string`

        - `idp_connection_type: optional string or null`

      - `FederatedIdentityActor object`

        A federated external workload authenticated via a verified OIDC token.

        Carries the verified issuer, subject, and audience claims from the
        presented JWT.

        - `type: optional "federated_identity_actor"`

          default: federated_identity_actor

        - `issuer: string`

        - `subject: string`

        - `audience: optional array of string`

        - `ip_address: optional string or null`

        - `user_agent: optional string or null`

      - `FederatedActor object`

        An external identity asserted by a trusted provider — a cloud-provider
        gateway or a customer-registered federation issuer — acting without an
        Anthropic-provisioned account or service account.

        - `type: optional "federated_actor"`

          default: federated_actor

        - `provider: Aws or Azure or Gcp or Oidc`

          - `Aws object`

            Asserting party: the AWS account the organization is bound to.

            - `type: optional "aws"`

              default: aws

            - `account_id: string`

            - `signed_principal: string`

              The AWS-signed ARN of the IAM principal that requested the token.

          - `Azure object`

            Asserting party: the Azure subscription the organization is bound to.

            - `type: optional "azure"`

              default: azure

            - `subscription_id: string`

          - `Gcp object`

            Asserting party: the GCP project the organization is bound to.

            - `type: optional "gcp"`

              default: gcp

            - `project_number: string`

          - `Oidc object`

            Asserting party: a customer-registered OIDC federation issuer.

            - `type: optional "oidc"`

              default: oidc

            - `issuer: optional string or null`

              The federation issuer's URL. Null when the presented credential failed verification.

        - `ip_address: optional string or null`

        - `subject: optional string or null`

          The provider's verified identifier for the caller; its form depends on the provider.

        - `user_agent: optional string or null`

      - `AttestedDeviceActor object`

        An attested mobile device authenticated via Apple App Attest.

        - `type: optional "attested_device_actor"`

          default: attested_device_actor

        - `external_client_id: string`

        - `kid_hash: string`

        - `ip_address: optional string or null`

        - `user_agent: optional string or null`

    - `claude_project_id: string`

      Tagged ID of the project the deletion targeted, e.g. "claude_proj_01HX...".

    - `id: optional string`

      Unique identifier for the activity e.g. 'activity_abcd1234'

    - `claude_file_id: optional string or null`

      Tagged ID of the file that was not deleted, e.g. "claude_file_01HX...".

    - `created_at: optional string`

      When this activity occurred.

      format: date-time

    - `organization_id: optional string or null`

      Organization ID this activity is associated with

    - `organization_uuid: optional string or null`

      Organization UUID where the activity occurred. Null when the activity is not tied to an organization (for example, login and logout events or calls to the Compliance API).

  - `ClaudeProjectFileUploaded object`

    A file was uploaded to a Claude project.

    - `type: optional "claude_project_file_uploaded"`

      default: claude_project_file_uploaded

    - `actor: APIActor or UserActor or UnauthenticatedUserActor or 9 more`

      - `APIActor object`

        - `type: optional "api_actor"`

          default: api_actor

        - `api_key_id: string`

        - `ip_address: string`

        - `user_agent: string`

      - `UserActor object`

        - `type: optional "user_actor"`

          default: user_actor

        - `email_address: string`

          format: email

        - `ip_address: string`

        - `user_agent: string`

        - `user_id: string`

      - `UnauthenticatedUserActor object`

        - `type: optional "unauthenticated_user_actor"`

          default: unauthenticated_user_actor

        - `ip_address: string`

        - `user_agent: string`

        - `unauthenticated_email_address: optional string or null`

          format: email

      - `AnthropicActor object`

        - `type: optional "anthropic_actor"`

          default: anthropic_actor

        - `email_address: optional string or null`

          format: email

      - `SystemActor object`

        Automated background processing performed by Anthropic systems, acting
        without a user or customer credential.

        - `type: optional "system_actor"`

          default: system_actor

        - `service: optional string or null`

          Name of the automated process that performed the action, when known.

      - `AgentActor object`

        An agent acting under its own identity rather than a user's.

        - `type: optional "agent_actor"`

          default: agent_actor

        - `agent_id: string`

          The agent's ID, such as "cagt_01HX...".

      - `AdminAPIKeyActor object`

        - `type: optional "admin_api_key_actor"`

          default: admin_api_key_actor

        - `admin_api_key_id: string`

        - `ip_address: string`

        - `user_agent: string`

      - `ServiceAccountActor object`

        - `type: optional "service_account_actor"`

          default: service_account_actor

        - `ip_address: string`

        - `service_account_id: string`

        - `user_agent: string`

      - `ScimDirectorySyncActor object`

        - `type: optional "scim_directory_sync_actor"`

          default: scim_directory_sync_actor

        - `directory_id: string`

        - `workos_event_id: string`

        - `idp_connection_type: optional string or null`

      - `FederatedIdentityActor object`

        A federated external workload authenticated via a verified OIDC token.

        Carries the verified issuer, subject, and audience claims from the
        presented JWT.

        - `type: optional "federated_identity_actor"`

          default: federated_identity_actor

        - `issuer: string`

        - `subject: string`

        - `audience: optional array of string`

        - `ip_address: optional string or null`

        - `user_agent: optional string or null`

      - `FederatedActor object`

        An external identity asserted by a trusted provider — a cloud-provider
        gateway or a customer-registered federation issuer — acting without an
        Anthropic-provisioned account or service account.

        - `type: optional "federated_actor"`

          default: federated_actor

        - `provider: Aws or Azure or Gcp or Oidc`

          - `Aws object`

            Asserting party: the AWS account the organization is bound to.

            - `type: optional "aws"`

              default: aws

            - `account_id: string`

            - `signed_principal: string`

              The AWS-signed ARN of the IAM principal that requested the token.

          - `Azure object`

            Asserting party: the Azure subscription the organization is bound to.

            - `type: optional "azure"`

              default: azure

            - `subscription_id: string`

          - `Gcp object`

            Asserting party: the GCP project the organization is bound to.

            - `type: optional "gcp"`

              default: gcp

            - `project_number: string`

          - `Oidc object`

            Asserting party: a customer-registered OIDC federation issuer.

            - `type: optional "oidc"`

              default: oidc

            - `issuer: optional string or null`

              The federation issuer's URL. Null when the presented credential failed verification.

        - `ip_address: optional string or null`

        - `subject: optional string or null`

          The provider's verified identifier for the caller; its form depends on the provider.

        - `user_agent: optional string or null`

      - `AttestedDeviceActor object`

        An attested mobile device authenticated via Apple App Attest.

        - `type: optional "attested_device_actor"`

          default: attested_device_actor

        - `external_client_id: string`

        - `kid_hash: string`

        - `ip_address: optional string or null`

        - `user_agent: optional string or null`

    - `claude_file_id: string`

      Tagged ID of the file that was uploaded, e.g. "claude_file_01HX...".

    - `claude_project_id: string`

      Tagged ID of the project the file was uploaded to, e.g. "claude_proj_01HX...".

    - `id: optional string`

      Unique identifier for the activity e.g. 'activity_abcd1234'

    - `created_at: optional string`

      When this activity occurred.

      format: date-time

    - `inference_hooks_not_checked_reason: optional "circuit_breaker_tripped" or "failed_open" or "unspecified" or null`

      Why this file was stored with no verdict from the Inference hooks endpoint. Absent when the file was checked. Absence does not prove that a check ran. The field is also absent in shadow mode, when the Inference hooks rollout percentage left the file out, where no check applies to this upload, and on records from before this field existed.

      - `"circuit_breaker_tripped"`

      - `"failed_open"`

      - `"unspecified"`

    - `organization_id: optional string or null`

      Organization ID this activity is associated with

    - `organization_uuid: optional string or null`

      Organization UUID where the activity occurred. Null when the activity is not tied to an organization (for example, login and logout events or calls to the Compliance API).

    - `purview_sensitivity_labels: optional Found or NotApplicable or Unreadable or NotChecked or null`

      The Microsoft Purview sensitivity labels that the file had when it was uploaded. Null or absent when no answer was recorded, for example because Anthropic had not enabled this field for the organization when the file was uploaded. An absent value does not show that the field was off. Only `found` with an empty `labels` means that the file had no label. `found` alone does not mean that the file had one, so a rule that looks for labeled files must test the entries of `labels` and not only `type`. Treat a `type` that you do not recognize as an answer that is not known. The values come from unsigned text inside the file, so they are a signal to alert on and not proof of how the file is classified. They are not encrypted with the organization's customer-managed key, if it has one.

      - `Found object`

        The file's labels were read. If `labels` is empty, every place where a file of this type can store a label was read, and the file has no label other than ones marked disabled or removed.

        - `type: optional "found"`

          default: found

        - `labels: optional array of object`

          The labels that the file applies, in no particular order: at most 16, and no two with the same `label_id` and `entra_tenant_id`. If there is at least one, others may exist, because part of the file could not be read, the file names more than 16, or an ID in it is not a GUID.

          - `label_id: string`

            ID of the label in Microsoft Purview, a lowercase GUID.

          - `entra_tenant_id: optional string or null`

            Directory (tenant) ID of the Microsoft Entra tenant that the label belongs to, a lowercase GUID. Null or absent when the file does not name exactly one tenant for the label, or names something that is not a GUID.

          - `has_protection: optional boolean or null`

            Whether the file says that the label encrypts it. Null or absent when the file does not say.

          - `label_name: optional string or null`

            The name that the file gives the label, at most 256 characters. Returned only in file metadata and on the files of chat messages, not in the Activity Feed. It can differ from the label's display name in Microsoft Purview, so use `label_id` to look that up. Null or absent when no name was recorded, for example because the file stores no usable name or was uploaded before Anthropic began recording names.

          - `set_at: optional string or null`

            When the file says the label was applied, in UTC and whole seconds. Null or absent when it gives no time that can be read.

            format: date-time

      - `NotApplicable object`

        Labels are not read from files of this type, whether or not such a file could hold one.

        - `type: optional "not_applicable"`

          default: not_applicable

      - `Unreadable object`

        No label could be read because of the file itself, for example because it is damaged or in an older Office format such as .doc.

        - `type: optional "unreadable"`

          default: unreadable

      - `NotChecked object`

        The read was not made or not completed for a reason that has nothing to do with the file's content, such as a timeout.

        - `type: optional "not_checked"`

          default: not_checked

    - `filename: optional string or null`

      **Deprecated**

      No longer populated: the feed carries the object id; resolve the name via the Compliance API.

  - `ClaudeProjectReported object`

    A Claude project was reported.

    - `type: optional "claude_project_reported"`

      default: claude_project_reported

    - `actor: APIActor or UserActor or UnauthenticatedUserActor or 9 more`

      - `APIActor object`

        - `type: optional "api_actor"`

          default: api_actor

        - `api_key_id: string`

        - `ip_address: string`

        - `user_agent: string`

      - `UserActor object`

        - `type: optional "user_actor"`

          default: user_actor

        - `email_address: string`

          format: email

        - `ip_address: string`

        - `user_agent: string`

        - `user_id: string`

      - `UnauthenticatedUserActor object`

        - `type: optional "unauthenticated_user_actor"`

          default: unauthenticated_user_actor

        - `ip_address: string`

        - `user_agent: string`

        - `unauthenticated_email_address: optional string or null`

          format: email

      - `AnthropicActor object`

        - `type: optional "anthropic_actor"`

          default: anthropic_actor

        - `email_address: optional string or null`

          format: email

      - `SystemActor object`

        Automated background processing performed by Anthropic systems, acting
        without a user or customer credential.

        - `type: optional "system_actor"`

          default: system_actor

        - `service: optional string or null`

          Name of the automated process that performed the action, when known.

      - `AgentActor object`

        An agent acting under its own identity rather than a user's.

        - `type: optional "agent_actor"`

          default: agent_actor

        - `agent_id: string`

          The agent's ID, such as "cagt_01HX...".

      - `AdminAPIKeyActor object`

        - `type: optional "admin_api_key_actor"`

          default: admin_api_key_actor

        - `admin_api_key_id: string`

        - `ip_address: string`

        - `user_agent: string`

      - `ServiceAccountActor object`

        - `type: optional "service_account_actor"`

          default: service_account_actor

        - `ip_address: string`

        - `service_account_id: string`

        - `user_agent: string`

      - `ScimDirectorySyncActor object`

        - `type: optional "scim_directory_sync_actor"`

          default: scim_directory_sync_actor

        - `directory_id: string`

        - `workos_event_id: string`

        - `idp_connection_type: optional string or null`

      - `FederatedIdentityActor object`

        A federated external workload authenticated via a verified OIDC token.

        Carries the verified issuer, subject, and audience claims from the
        presented JWT.

        - `type: optional "federated_identity_actor"`

          default: federated_identity_actor

        - `issuer: string`

        - `subject: string`

        - `audience: optional array of string`

        - `ip_address: optional string or null`

        - `user_agent: optional string or null`

      - `FederatedActor object`

        An external identity asserted by a trusted provider — a cloud-provider
        gateway or a customer-registered federation issuer — acting without an
        Anthropic-provisioned account or service account.

        - `type: optional "federated_actor"`

          default: federated_actor

        - `provider: Aws or Azure or Gcp or Oidc`

          - `Aws object`

            Asserting party: the AWS account the organization is bound to.

            - `type: optional "aws"`

              default: aws

            - `account_id: string`

            - `signed_principal: string`

              The AWS-signed ARN of the IAM principal that requested the token.

          - `Azure object`

            Asserting party: the Azure subscription the organization is bound to.

            - `type: optional "azure"`

              default: azure

            - `subscription_id: string`

          - `Gcp object`

            Asserting party: the GCP project the organization is bound to.

            - `type: optional "gcp"`

              default: gcp

            - `project_number: string`

          - `Oidc object`

            Asserting party: a customer-registered OIDC federation issuer.

            - `type: optional "oidc"`

              default: oidc

            - `issuer: optional string or null`

              The federation issuer's URL. Null when the presented credential failed verification.

        - `ip_address: optional string or null`

        - `subject: optional string or null`

          The provider's verified identifier for the caller; its form depends on the provider.

        - `user_agent: optional string or null`

      - `AttestedDeviceActor object`

        An attested mobile device authenticated via Apple App Attest.

        - `type: optional "attested_device_actor"`

          default: attested_device_actor

        - `external_client_id: string`

        - `kid_hash: string`

        - `ip_address: optional string or null`

        - `user_agent: optional string or null`

    - `claude_project_id: string`

      Tagged ID of the project that was reported, e.g. "claude_proj_01HX...".

    - `id: optional string`

      Unique identifier for the activity e.g. 'activity_abcd1234'

    - `created_at: optional string`

      When this activity occurred.

      format: date-time

    - `organization_id: optional string or null`

      Organization ID this activity is associated with

    - `organization_uuid: optional string or null`

      Organization UUID where the activity occurred. Null when the activity is not tied to an organization (for example, login and logout events or calls to the Compliance API).

  - `ClaudeProjectSharingUpdated object`

    A Claude project's sharing settings were updated.

    - `type: optional "claude_project_sharing_updated"`

      default: claude_project_sharing_updated

    - `actor: APIActor or UserActor or UnauthenticatedUserActor or 9 more`

      - `APIActor object`

        - `type: optional "api_actor"`

          default: api_actor

        - `api_key_id: string`

        - `ip_address: string`

        - `user_agent: string`

      - `UserActor object`

        - `type: optional "user_actor"`

          default: user_actor

        - `email_address: string`

          format: email

        - `ip_address: string`

        - `user_agent: string`

        - `user_id: string`

      - `UnauthenticatedUserActor object`

        - `type: optional "unauthenticated_user_actor"`

          default: unauthenticated_user_actor

        - `ip_address: string`

        - `user_agent: string`

        - `unauthenticated_email_address: optional string or null`

          format: email

      - `AnthropicActor object`

        - `type: optional "anthropic_actor"`

          default: anthropic_actor

        - `email_address: optional string or null`

          format: email

      - `SystemActor object`

        Automated background processing performed by Anthropic systems, acting
        without a user or customer credential.

        - `type: optional "system_actor"`

          default: system_actor

        - `service: optional string or null`

          Name of the automated process that performed the action, when known.

      - `AgentActor object`

        An agent acting under its own identity rather than a user's.

        - `type: optional "agent_actor"`

          default: agent_actor

        - `agent_id: string`

          The agent's ID, such as "cagt_01HX...".

      - `AdminAPIKeyActor object`

        - `type: optional "admin_api_key_actor"`

          default: admin_api_key_actor

        - `admin_api_key_id: string`

        - `ip_address: string`

        - `user_agent: string`

      - `ServiceAccountActor object`

        - `type: optional "service_account_actor"`

          default: service_account_actor

        - `ip_address: string`

        - `service_account_id: string`

        - `user_agent: string`

      - `ScimDirectorySyncActor object`

        - `type: optional "scim_directory_sync_actor"`

          default: scim_directory_sync_actor

        - `directory_id: string`

        - `workos_event_id: string`

        - `idp_connection_type: optional string or null`

      - `FederatedIdentityActor object`

        A federated external workload authenticated via a verified OIDC token.

        Carries the verified issuer, subject, and audience claims from the
        presented JWT.

        - `type: optional "federated_identity_actor"`

          default: federated_identity_actor

        - `issuer: string`

        - `subject: string`

        - `audience: optional array of string`

        - `ip_address: optional string or null`

        - `user_agent: optional string or null`

      - `FederatedActor object`

        An external identity asserted by a trusted provider — a cloud-provider
        gateway or a customer-registered federation issuer — acting without an
        Anthropic-provisioned account or service account.

        - `type: optional "federated_actor"`

          default: federated_actor

        - `provider: Aws or Azure or Gcp or Oidc`

          - `Aws object`

            Asserting party: the AWS account the organization is bound to.

            - `type: optional "aws"`

              default: aws

            - `account_id: string`

            - `signed_principal: string`

              The AWS-signed ARN of the IAM principal that requested the token.

          - `Azure object`

            Asserting party: the Azure subscription the organization is bound to.

            - `type: optional "azure"`

              default: azure

            - `subscription_id: string`

          - `Gcp object`

            Asserting party: the GCP project the organization is bound to.

            - `type: optional "gcp"`

              default: gcp

            - `project_number: string`

          - `Oidc object`

            Asserting party: a customer-registered OIDC federation issuer.

            - `type: optional "oidc"`

              default: oidc

            - `issuer: optional string or null`

              The federation issuer's URL. Null when the presented credential failed verification.

        - `ip_address: optional string or null`

        - `subject: optional string or null`

          The provider's verified identifier for the caller; its form depends on the provider.

        - `user_agent: optional string or null`

      - `AttestedDeviceActor object`

        An attested mobile device authenticated via Apple App Attest.

        - `type: optional "attested_device_actor"`

          default: attested_device_actor

        - `external_client_id: string`

        - `kid_hash: string`

        - `ip_address: optional string or null`

        - `user_agent: optional string or null`

    - `audience: array of Public or Organization`

      Sharing audience for the project. If empty, it's only visible to the creating user.

      - `Public object`

        Sharing audience: public.

        - `type: optional "public"`

          default: public

      - `Organization object`

        Sharing audience: the project is visible to members of the owning organization.

        - `type: optional "organization"`

          default: organization

    - `claude_project_id: string`

      The project's identifier, e.g. "claude_proj_01Ab...".

    - `id: optional string`

      Unique identifier for the activity e.g. 'activity_abcd1234'

    - `created_at: optional string`

      When this activity occurred.

      format: date-time

    - `organization_id: optional string or null`

      Organization ID this activity is associated with

    - `organization_uuid: optional string or null`

      Organization UUID where the activity occurred. Null when the activity is not tied to an organization (for example, login and logout events or calls to the Compliance API).

  - `ClaudeProjectViewed object`

    A Claude project was viewed.

    - `type: optional "claude_project_viewed"`

      default: claude_project_viewed

    - `actor: APIActor or UserActor or UnauthenticatedUserActor or 9 more`

      - `APIActor object`

        - `type: optional "api_actor"`

          default: api_actor

        - `api_key_id: string`

        - `ip_address: string`

        - `user_agent: string`

      - `UserActor object`

        - `type: optional "user_actor"`

          default: user_actor

        - `email_address: string`

          format: email

        - `ip_address: string`

        - `user_agent: string`

        - `user_id: string`

      - `UnauthenticatedUserActor object`

        - `type: optional "unauthenticated_user_actor"`

          default: unauthenticated_user_actor

        - `ip_address: string`

        - `user_agent: string`

        - `unauthenticated_email_address: optional string or null`

          format: email

      - `AnthropicActor object`

        - `type: optional "anthropic_actor"`

          default: anthropic_actor

        - `email_address: optional string or null`

          format: email

      - `SystemActor object`

        Automated background processing performed by Anthropic systems, acting
        without a user or customer credential.

        - `type: optional "system_actor"`

          default: system_actor

        - `service: optional string or null`

          Name of the automated process that performed the action, when known.

      - `AgentActor object`

        An agent acting under its own identity rather than a user's.

        - `type: optional "agent_actor"`

          default: agent_actor

        - `agent_id: string`

          The agent's ID, such as "cagt_01HX...".

      - `AdminAPIKeyActor object`

        - `type: optional "admin_api_key_actor"`

          default: admin_api_key_actor

        - `admin_api_key_id: string`

        - `ip_address: string`

        - `user_agent: string`

      - `ServiceAccountActor object`

        - `type: optional "service_account_actor"`

          default: service_account_actor

        - `ip_address: string`

        - `service_account_id: string`

        - `user_agent: string`

      - `ScimDirectorySyncActor object`

        - `type: optional "scim_directory_sync_actor"`

          default: scim_directory_sync_actor

        - `directory_id: string`

        - `workos_event_id: string`

        - `idp_connection_type: optional string or null`

      - `FederatedIdentityActor object`

        A federated external workload authenticated via a verified OIDC token.

        Carries the verified issuer, subject, and audience claims from the
        presented JWT.

        - `type: optional "federated_identity_actor"`

          default: federated_identity_actor

        - `issuer: string`

        - `subject: string`

        - `audience: optional array of string`

        - `ip_address: optional string or null`

        - `user_agent: optional string or null`

      - `FederatedActor object`

        An external identity asserted by a trusted provider — a cloud-provider
        gateway or a customer-registered federation issuer — acting without an
        Anthropic-provisioned account or service account.

        - `type: optional "federated_actor"`

          default: federated_actor

        - `provider: Aws or Azure or Gcp or Oidc`

          - `Aws object`

            Asserting party: the AWS account the organization is bound to.

            - `type: optional "aws"`

              default: aws

            - `account_id: string`

            - `signed_principal: string`

              The AWS-signed ARN of the IAM principal that requested the token.

          - `Azure object`

            Asserting party: the Azure subscription the organization is bound to.

            - `type: optional "azure"`

              default: azure

            - `subscription_id: string`

          - `Gcp object`

            Asserting party: the GCP project the organization is bound to.

            - `type: optional "gcp"`

              default: gcp

            - `project_number: string`

          - `Oidc object`

            Asserting party: a customer-registered OIDC federation issuer.

            - `type: optional "oidc"`

              default: oidc

            - `issuer: optional string or null`

              The federation issuer's URL. Null when the presented credential failed verification.

        - `ip_address: optional string or null`

        - `subject: optional string or null`

          The provider's verified identifier for the caller; its form depends on the provider.

        - `user_agent: optional string or null`

      - `AttestedDeviceActor object`

        An attested mobile device authenticated via Apple App Attest.

        - `type: optional "attested_device_actor"`

          default: attested_device_actor

        - `external_client_id: string`

        - `kid_hash: string`

        - `ip_address: optional string or null`

        - `user_agent: optional string or null`

    - `claude_project_id: string`

      Tagged ID of the project that was viewed, e.g. "claude_proj_01HX...".

    - `id: optional string`

      Unique identifier for the activity e.g. 'activity_abcd1234'

    - `created_at: optional string`

      When this activity occurred.

      format: date-time

    - `organization_id: optional string or null`

      Organization ID this activity is associated with

    - `organization_uuid: optional string or null`

      Organization UUID where the activity occurred. Null when the activity is not tied to an organization (for example, login and logout events or calls to the Compliance API).

    - `preview_only: optional boolean or null`

      Whether only the project's summary metadata was viewed rather than the full project.

  - `ClaudePubsecIdentityConfigured object`

    SAML IdP configuration updated for a public sector organization.

    - `type: optional "claude_pubsec_identity_configured"`

      default: claude_pubsec_identity_configured

    - `actor: APIActor or UserActor or UnauthenticatedUserActor or 9 more`

      - `APIActor object`

        - `type: optional "api_actor"`

          default: api_actor

        - `api_key_id: string`

        - `ip_address: string`

        - `user_agent: string`

      - `UserActor object`

        - `type: optional "user_actor"`

          default: user_actor

        - `email_address: string`

          format: email

        - `ip_address: string`

        - `user_agent: string`

        - `user_id: string`

      - `UnauthenticatedUserActor object`

        - `type: optional "unauthenticated_user_actor"`

          default: unauthenticated_user_actor

        - `ip_address: string`

        - `user_agent: string`

        - `unauthenticated_email_address: optional string or null`

          format: email

      - `AnthropicActor object`

        - `type: optional "anthropic_actor"`

          default: anthropic_actor

        - `email_address: optional string or null`

          format: email

      - `SystemActor object`

        Automated background processing performed by Anthropic systems, acting
        without a user or customer credential.

        - `type: optional "system_actor"`

          default: system_actor

        - `service: optional string or null`

          Name of the automated process that performed the action, when known.

      - `AgentActor object`

        An agent acting under its own identity rather than a user's.

        - `type: optional "agent_actor"`

          default: agent_actor

        - `agent_id: string`

          The agent's ID, such as "cagt_01HX...".

      - `AdminAPIKeyActor object`

        - `type: optional "admin_api_key_actor"`

          default: admin_api_key_actor

        - `admin_api_key_id: string`

        - `ip_address: string`

        - `user_agent: string`

      - `ServiceAccountActor object`

        - `type: optional "service_account_actor"`

          default: service_account_actor

        - `ip_address: string`

        - `service_account_id: string`

        - `user_agent: string`

      - `ScimDirectorySyncActor object`

        - `type: optional "scim_directory_sync_actor"`

          default: scim_directory_sync_actor

        - `directory_id: string`

        - `workos_event_id: string`

        - `idp_connection_type: optional string or null`

      - `FederatedIdentityActor object`

        A federated external workload authenticated via a verified OIDC token.

        Carries the verified issuer, subject, and audience claims from the
        presented JWT.

        - `type: optional "federated_identity_actor"`

          default: federated_identity_actor

        - `issuer: string`

        - `subject: string`

        - `audience: optional array of string`

        - `ip_address: optional string or null`

        - `user_agent: optional string or null`

      - `FederatedActor object`

        An external identity asserted by a trusted provider — a cloud-provider
        gateway or a customer-registered federation issuer — acting without an
        Anthropic-provisioned account or service account.

        - `type: optional "federated_actor"`

          default: federated_actor

        - `provider: Aws or Azure or Gcp or Oidc`

          - `Aws object`

            Asserting party: the AWS account the organization is bound to.

            - `type: optional "aws"`

              default: aws

            - `account_id: string`

            - `signed_principal: string`

              The AWS-signed ARN of the IAM principal that requested the token.

          - `Azure object`

            Asserting party: the Azure subscription the organization is bound to.

            - `type: optional "azure"`

              default: azure

            - `subscription_id: string`

          - `Gcp object`

            Asserting party: the GCP project the organization is bound to.

            - `type: optional "gcp"`

              default: gcp

            - `project_number: string`

          - `Oidc object`

            Asserting party: a customer-registered OIDC federation issuer.

            - `type: optional "oidc"`

              default: oidc

            - `issuer: optional string or null`

              The federation issuer's URL. Null when the presented credential failed verification.

        - `ip_address: optional string or null`

        - `subject: optional string or null`

          The provider's verified identifier for the caller; its form depends on the provider.

        - `user_agent: optional string or null`

      - `AttestedDeviceActor object`

        An attested mobile device authenticated via Apple App Attest.

        - `type: optional "attested_device_actor"`

          default: attested_device_actor

        - `external_client_id: string`

        - `kid_hash: string`

        - `ip_address: optional string or null`

        - `user_agent: optional string or null`

    - `idp_saml_config_updated: boolean`

    - `magic_link_toggled: boolean`

    - `id: optional string`

      Unique identifier for the activity e.g. 'activity_abcd1234'

    - `created_at: optional string`

      When this activity occurred.

      format: date-time

    - `magic_link_enabled: optional boolean or null`

    - `organization_id: optional string or null`

      Organization ID this activity is associated with

    - `organization_uuid: optional string or null`

      Organization UUID where the activity occurred. Null when the activity is not tied to an organization (for example, login and logout events or calls to the Compliance API).

  - `RbacRoleAssigned object`

    Admin assigned an RBAC custom role to a principal.

    - `type: optional "rbac_role_assigned"`

      default: rbac_role_assigned

    - `actor: APIActor or UserActor or UnauthenticatedUserActor or 9 more`

      - `APIActor object`

        - `type: optional "api_actor"`

          default: api_actor

        - `api_key_id: string`

        - `ip_address: string`

        - `user_agent: string`

      - `UserActor object`

        - `type: optional "user_actor"`

          default: user_actor

        - `email_address: string`

          format: email

        - `ip_address: string`

        - `user_agent: string`

        - `user_id: string`

      - `UnauthenticatedUserActor object`

        - `type: optional "unauthenticated_user_actor"`

          default: unauthenticated_user_actor

        - `ip_address: string`

        - `user_agent: string`

        - `unauthenticated_email_address: optional string or null`

          format: email

      - `AnthropicActor object`

        - `type: optional "anthropic_actor"`

          default: anthropic_actor

        - `email_address: optional string or null`

          format: email

      - `SystemActor object`

        Automated background processing performed by Anthropic systems, acting
        without a user or customer credential.

        - `type: optional "system_actor"`

          default: system_actor

        - `service: optional string or null`

          Name of the automated process that performed the action, when known.

      - `AgentActor object`

        An agent acting under its own identity rather than a user's.

        - `type: optional "agent_actor"`

          default: agent_actor

        - `agent_id: string`

          The agent's ID, such as "cagt_01HX...".

      - `AdminAPIKeyActor object`

        - `type: optional "admin_api_key_actor"`

          default: admin_api_key_actor

        - `admin_api_key_id: string`

        - `ip_address: string`

        - `user_agent: string`

      - `ServiceAccountActor object`

        - `type: optional "service_account_actor"`

          default: service_account_actor

        - `ip_address: string`

        - `service_account_id: string`

        - `user_agent: string`

      - `ScimDirectorySyncActor object`

        - `type: optional "scim_directory_sync_actor"`

          default: scim_directory_sync_actor

        - `directory_id: string`

        - `workos_event_id: string`

        - `idp_connection_type: optional string or null`

      - `FederatedIdentityActor object`

        A federated external workload authenticated via a verified OIDC token.

        Carries the verified issuer, subject, and audience claims from the
        presented JWT.

        - `type: optional "federated_identity_actor"`

          default: federated_identity_actor

        - `issuer: string`

        - `subject: string`

        - `audience: optional array of string`

        - `ip_address: optional string or null`

        - `user_agent: optional string or null`

      - `FederatedActor object`

        An external identity asserted by a trusted provider — a cloud-provider
        gateway or a customer-registered federation issuer — acting without an
        Anthropic-provisioned account or service account.

        - `type: optional "federated_actor"`

          default: federated_actor

        - `provider: Aws or Azure or Gcp or Oidc`

          - `Aws object`

            Asserting party: the AWS account the organization is bound to.

            - `type: optional "aws"`

              default: aws

            - `account_id: string`

            - `signed_principal: string`

              The AWS-signed ARN of the IAM principal that requested the token.

          - `Azure object`

            Asserting party: the Azure subscription the organization is bound to.

            - `type: optional "azure"`

              default: azure

            - `subscription_id: string`

          - `Gcp object`

            Asserting party: the GCP project the organization is bound to.

            - `type: optional "gcp"`

              default: gcp

            - `project_number: string`

          - `Oidc object`

            Asserting party: a customer-registered OIDC federation issuer.

            - `type: optional "oidc"`

              default: oidc

            - `issuer: optional string or null`

              The federation issuer's URL. Null when the presented credential failed verification.

        - `ip_address: optional string or null`

        - `subject: optional string or null`

          The provider's verified identifier for the caller; its form depends on the provider.

        - `user_agent: optional string or null`

      - `AttestedDeviceActor object`

        An attested mobile device authenticated via Apple App Attest.

        - `type: optional "attested_device_actor"`

          default: attested_device_actor

        - `external_client_id: string`

        - `kid_hash: string`

        - `ip_address: optional string or null`

        - `user_agent: optional string or null`

    - `principal_id: string`

      Tagged ID of the principal

    - `principal_type: string`

      Type of principal: account, group, or service_account

    - `role_id: string`

      Tagged ID of the role

    - `id: optional string`

      Unique identifier for the activity e.g. 'activity_abcd1234'

    - `created_at: optional string`

      When this activity occurred.

      format: date-time

    - `organization_id: optional string or null`

      Organization ID this activity is associated with

    - `organization_uuid: optional string or null`

      Organization UUID where the activity occurred. Null when the activity is not tied to an organization (for example, login and logout events or calls to the Compliance API).

  - `RbacRoleCreated object`

    Admin created an RBAC custom role.

    - `type: optional "rbac_role_created"`

      default: rbac_role_created

    - `actor: APIActor or UserActor or UnauthenticatedUserActor or 9 more`

      - `APIActor object`

        - `type: optional "api_actor"`

          default: api_actor

        - `api_key_id: string`

        - `ip_address: string`

        - `user_agent: string`

      - `UserActor object`

        - `type: optional "user_actor"`

          default: user_actor

        - `email_address: string`

          format: email

        - `ip_address: string`

        - `user_agent: string`

        - `user_id: string`

      - `UnauthenticatedUserActor object`

        - `type: optional "unauthenticated_user_actor"`

          default: unauthenticated_user_actor

        - `ip_address: string`

        - `user_agent: string`

        - `unauthenticated_email_address: optional string or null`

          format: email

      - `AnthropicActor object`

        - `type: optional "anthropic_actor"`

          default: anthropic_actor

        - `email_address: optional string or null`

          format: email

      - `SystemActor object`

        Automated background processing performed by Anthropic systems, acting
        without a user or customer credential.

        - `type: optional "system_actor"`

          default: system_actor

        - `service: optional string or null`

          Name of the automated process that performed the action, when known.

      - `AgentActor object`

        An agent acting under its own identity rather than a user's.

        - `type: optional "agent_actor"`

          default: agent_actor

        - `agent_id: string`

          The agent's ID, such as "cagt_01HX...".

      - `AdminAPIKeyActor object`

        - `type: optional "admin_api_key_actor"`

          default: admin_api_key_actor

        - `admin_api_key_id: string`

        - `ip_address: string`

        - `user_agent: string`

      - `ServiceAccountActor object`

        - `type: optional "service_account_actor"`

          default: service_account_actor

        - `ip_address: string`

        - `service_account_id: string`

        - `user_agent: string`

      - `ScimDirectorySyncActor object`

        - `type: optional "scim_directory_sync_actor"`

          default: scim_directory_sync_actor

        - `directory_id: string`

        - `workos_event_id: string`

        - `idp_connection_type: optional string or null`

      - `FederatedIdentityActor object`

        A federated external workload authenticated via a verified OIDC token.

        Carries the verified issuer, subject, and audience claims from the
        presented JWT.

        - `type: optional "federated_identity_actor"`

          default: federated_identity_actor

        - `issuer: string`

        - `subject: string`

        - `audience: optional array of string`

        - `ip_address: optional string or null`

        - `user_agent: optional string or null`

      - `FederatedActor object`

        An external identity asserted by a trusted provider — a cloud-provider
        gateway or a customer-registered federation issuer — acting without an
        Anthropic-provisioned account or service account.

        - `type: optional "federated_actor"`

          default: federated_actor

        - `provider: Aws or Azure or Gcp or Oidc`

          - `Aws object`

            Asserting party: the AWS account the organization is bound to.

            - `type: optional "aws"`

              default: aws

            - `account_id: string`

            - `signed_principal: string`

              The AWS-signed ARN of the IAM principal that requested the token.

          - `Azure object`

            Asserting party: the Azure subscription the organization is bound to.

            - `type: optional "azure"`

              default: azure

            - `subscription_id: string`

          - `Gcp object`

            Asserting party: the GCP project the organization is bound to.

            - `type: optional "gcp"`

              default: gcp

            - `project_number: string`

          - `Oidc object`

            Asserting party: a customer-registered OIDC federation issuer.

            - `type: optional "oidc"`

              default: oidc

            - `issuer: optional string or null`

              The federation issuer's URL. Null when the presented credential failed verification.

        - `ip_address: optional string or null`

        - `subject: optional string or null`

          The provider's verified identifier for the caller; its form depends on the provider.

        - `user_agent: optional string or null`

      - `AttestedDeviceActor object`

        An attested mobile device authenticated via Apple App Attest.

        - `type: optional "attested_device_actor"`

          default: attested_device_actor

        - `external_client_id: string`

        - `kid_hash: string`

        - `ip_address: optional string or null`

        - `user_agent: optional string or null`

    - `role_id: string`

      Tagged ID of the created role

    - `role_name: string`

      Name of the created role

    - `id: optional string`

      Unique identifier for the activity e.g. 'activity_abcd1234'

    - `created_at: optional string`

      When this activity occurred.

      format: date-time

    - `organization_id: optional string or null`

      Organization ID this activity is associated with

    - `organization_uuid: optional string or null`

      Organization UUID where the activity occurred. Null when the activity is not tied to an organization (for example, login and logout events or calls to the Compliance API).

  - `RbacRoleDeleted object`

    Admin deleted an RBAC custom role.

    - `type: optional "rbac_role_deleted"`

      default: rbac_role_deleted

    - `actor: APIActor or UserActor or UnauthenticatedUserActor or 9 more`

      - `APIActor object`

        - `type: optional "api_actor"`

          default: api_actor

        - `api_key_id: string`

        - `ip_address: string`

        - `user_agent: string`

      - `UserActor object`

        - `type: optional "user_actor"`

          default: user_actor

        - `email_address: string`

          format: email

        - `ip_address: string`

        - `user_agent: string`

        - `user_id: string`

      - `UnauthenticatedUserActor object`

        - `type: optional "unauthenticated_user_actor"`

          default: unauthenticated_user_actor

        - `ip_address: string`

        - `user_agent: string`

        - `unauthenticated_email_address: optional string or null`

          format: email

      - `AnthropicActor object`

        - `type: optional "anthropic_actor"`

          default: anthropic_actor

        - `email_address: optional string or null`

          format: email

      - `SystemActor object`

        Automated background processing performed by Anthropic systems, acting
        without a user or customer credential.

        - `type: optional "system_actor"`

          default: system_actor

        - `service: optional string or null`

          Name of the automated process that performed the action, when known.

      - `AgentActor object`

        An agent acting under its own identity rather than a user's.

        - `type: optional "agent_actor"`

          default: agent_actor

        - `agent_id: string`

          The agent's ID, such as "cagt_01HX...".

      - `AdminAPIKeyActor object`

        - `type: optional "admin_api_key_actor"`

          default: admin_api_key_actor

        - `admin_api_key_id: string`

        - `ip_address: string`

        - `user_agent: string`

      - `ServiceAccountActor object`

        - `type: optional "service_account_actor"`

          default: service_account_actor

        - `ip_address: string`

        - `service_account_id: string`

        - `user_agent: string`

      - `ScimDirectorySyncActor object`

        - `type: optional "scim_directory_sync_actor"`

          default: scim_directory_sync_actor

        - `directory_id: string`

        - `workos_event_id: string`

        - `idp_connection_type: optional string or null`

      - `FederatedIdentityActor object`

        A federated external workload authenticated via a verified OIDC token.

        Carries the verified issuer, subject, and audience claims from the
        presented JWT.

        - `type: optional "federated_identity_actor"`

          default: federated_identity_actor

        - `issuer: string`

        - `subject: string`

        - `audience: optional array of string`

        - `ip_address: optional string or null`

        - `user_agent: optional string or null`

      - `FederatedActor object`

        An external identity asserted by a trusted provider — a cloud-provider
        gateway or a customer-registered federation issuer — acting without an
        Anthropic-provisioned account or service account.

        - `type: optional "federated_actor"`

          default: federated_actor

        - `provider: Aws or Azure or Gcp or Oidc`

          - `Aws object`

            Asserting party: the AWS account the organization is bound to.

            - `type: optional "aws"`

              default: aws

            - `account_id: string`

            - `signed_principal: string`

              The AWS-signed ARN of the IAM principal that requested the token.

          - `Azure object`

            Asserting party: the Azure subscription the organization is bound to.

            - `type: optional "azure"`

              default: azure

            - `subscription_id: string`

          - `Gcp object`

            Asserting party: the GCP project the organization is bound to.

            - `type: optional "gcp"`

              default: gcp

            - `project_number: string`

          - `Oidc object`

            Asserting party: a customer-registered OIDC federation issuer.

            - `type: optional "oidc"`

              default: oidc

            - `issuer: optional string or null`

              The federation issuer's URL. Null when the presented credential failed verification.

        - `ip_address: optional string or null`

        - `subject: optional string or null`

          The provider's verified identifier for the caller; its form depends on the provider.

        - `user_agent: optional string or null`

      - `AttestedDeviceActor object`

        An attested mobile device authenticated via Apple App Attest.

        - `type: optional "attested_device_actor"`

          default: attested_device_actor

        - `external_client_id: string`

        - `kid_hash: string`

        - `ip_address: optional string or null`

        - `user_agent: optional string or null`

    - `role_id: string`

      Tagged ID of the deleted role

    - `id: optional string`

      Unique identifier for the activity e.g. 'activity_abcd1234'

    - `created_at: optional string`

      When this activity occurred.

      format: date-time

    - `organization_id: optional string or null`

      Organization ID this activity is associated with

    - `organization_uuid: optional string or null`

      Organization UUID where the activity occurred. Null when the activity is not tied to an organization (for example, login and logout events or calls to the Compliance API).

  - `RbacRoleGrantUpdated object`

    Admin requested a capability grant for an RBAC custom role, or removed it.

    Records the admin's change to the role. Whether the grant is currently in
    effect on the role is reported separately.

    - `type: optional "rbac_role_grant_updated"`

      default: rbac_role_grant_updated

    - `action: "removed" or "requested" or "unspecified"`

      Whether the grant was requested for the role or removed from it

      - `"removed"`

      - `"requested"`

      - `"unspecified"`

    - `actor: APIActor or UserActor or UnauthenticatedUserActor or 9 more`

      - `APIActor object`

        - `type: optional "api_actor"`

          default: api_actor

        - `api_key_id: string`

        - `ip_address: string`

        - `user_agent: string`

      - `UserActor object`

        - `type: optional "user_actor"`

          default: user_actor

        - `email_address: string`

          format: email

        - `ip_address: string`

        - `user_agent: string`

        - `user_id: string`

      - `UnauthenticatedUserActor object`

        - `type: optional "unauthenticated_user_actor"`

          default: unauthenticated_user_actor

        - `ip_address: string`

        - `user_agent: string`

        - `unauthenticated_email_address: optional string or null`

          format: email

      - `AnthropicActor object`

        - `type: optional "anthropic_actor"`

          default: anthropic_actor

        - `email_address: optional string or null`

          format: email

      - `SystemActor object`

        Automated background processing performed by Anthropic systems, acting
        without a user or customer credential.

        - `type: optional "system_actor"`

          default: system_actor

        - `service: optional string or null`

          Name of the automated process that performed the action, when known.

      - `AgentActor object`

        An agent acting under its own identity rather than a user's.

        - `type: optional "agent_actor"`

          default: agent_actor

        - `agent_id: string`

          The agent's ID, such as "cagt_01HX...".

      - `AdminAPIKeyActor object`

        - `type: optional "admin_api_key_actor"`

          default: admin_api_key_actor

        - `admin_api_key_id: string`

        - `ip_address: string`

        - `user_agent: string`

      - `ServiceAccountActor object`

        - `type: optional "service_account_actor"`

          default: service_account_actor

        - `ip_address: string`

        - `service_account_id: string`

        - `user_agent: string`

      - `ScimDirectorySyncActor object`

        - `type: optional "scim_directory_sync_actor"`

          default: scim_directory_sync_actor

        - `directory_id: string`

        - `workos_event_id: string`

        - `idp_connection_type: optional string or null`

      - `FederatedIdentityActor object`

        A federated external workload authenticated via a verified OIDC token.

        Carries the verified issuer, subject, and audience claims from the
        presented JWT.

        - `type: optional "federated_identity_actor"`

          default: federated_identity_actor

        - `issuer: string`

        - `subject: string`

        - `audience: optional array of string`

        - `ip_address: optional string or null`

        - `user_agent: optional string or null`

      - `FederatedActor object`

        An external identity asserted by a trusted provider — a cloud-provider
        gateway or a customer-registered federation issuer — acting without an
        Anthropic-provisioned account or service account.

        - `type: optional "federated_actor"`

          default: federated_actor

        - `provider: Aws or Azure or Gcp or Oidc`

          - `Aws object`

            Asserting party: the AWS account the organization is bound to.

            - `type: optional "aws"`

              default: aws

            - `account_id: string`

            - `signed_principal: string`

              The AWS-signed ARN of the IAM principal that requested the token.

          - `Azure object`

            Asserting party: the Azure subscription the organization is bound to.

            - `type: optional "azure"`

              default: azure

            - `subscription_id: string`

          - `Gcp object`

            Asserting party: the GCP project the organization is bound to.

            - `type: optional "gcp"`

              default: gcp

            - `project_number: string`

          - `Oidc object`

            Asserting party: a customer-registered OIDC federation issuer.

            - `type: optional "oidc"`

              default: oidc

            - `issuer: optional string or null`

              The federation issuer's URL. Null when the presented credential failed verification.

        - `ip_address: optional string or null`

        - `subject: optional string or null`

          The provider's verified identifier for the caller; its form depends on the provider.

        - `user_agent: optional string or null`

      - `AttestedDeviceActor object`

        An attested mobile device authenticated via Apple App Attest.

        - `type: optional "attested_device_actor"`

          default: attested_device_actor

        - `external_client_id: string`

        - `kid_hash: string`

        - `ip_address: optional string or null`

        - `user_agent: optional string or null`

    - `grant_type: string`

      The type of capability grant

    - `role_id: string`

      Tagged ID of the role

    - `id: optional string`

      Unique identifier for the activity e.g. 'activity_abcd1234'

    - `created_at: optional string`

      When this activity occurred.

      format: date-time

    - `organization_id: optional string or null`

      Organization ID this activity is associated with

    - `organization_uuid: optional string or null`

      Organization UUID where the activity occurred. Null when the activity is not tied to an organization (for example, login and logout events or calls to the Compliance API).

  - `RbacRolePermissionAdded object`

    A permission was added to an RBAC custom role.

    A request records one activity per permission it asks to add, including any
    the role already had, so a retry still leaves a complete audit record.

    - `type: optional "rbac_role_permission_added"`

      default: rbac_role_permission_added

    - `action: string`

      Action permitted on the resource

    - `actor: APIActor or UserActor or UnauthenticatedUserActor or 9 more`

      - `APIActor object`

        - `type: optional "api_actor"`

          default: api_actor

        - `api_key_id: string`

        - `ip_address: string`

        - `user_agent: string`

      - `UserActor object`

        - `type: optional "user_actor"`

          default: user_actor

        - `email_address: string`

          format: email

        - `ip_address: string`

        - `user_agent: string`

        - `user_id: string`

      - `UnauthenticatedUserActor object`

        - `type: optional "unauthenticated_user_actor"`

          default: unauthenticated_user_actor

        - `ip_address: string`

        - `user_agent: string`

        - `unauthenticated_email_address: optional string or null`

          format: email

      - `AnthropicActor object`

        - `type: optional "anthropic_actor"`

          default: anthropic_actor

        - `email_address: optional string or null`

          format: email

      - `SystemActor object`

        Automated background processing performed by Anthropic systems, acting
        without a user or customer credential.

        - `type: optional "system_actor"`

          default: system_actor

        - `service: optional string or null`

          Name of the automated process that performed the action, when known.

      - `AgentActor object`

        An agent acting under its own identity rather than a user's.

        - `type: optional "agent_actor"`

          default: agent_actor

        - `agent_id: string`

          The agent's ID, such as "cagt_01HX...".

      - `AdminAPIKeyActor object`

        - `type: optional "admin_api_key_actor"`

          default: admin_api_key_actor

        - `admin_api_key_id: string`

        - `ip_address: string`

        - `user_agent: string`

      - `ServiceAccountActor object`

        - `type: optional "service_account_actor"`

          default: service_account_actor

        - `ip_address: string`

        - `service_account_id: string`

        - `user_agent: string`

      - `ScimDirectorySyncActor object`

        - `type: optional "scim_directory_sync_actor"`

          default: scim_directory_sync_actor

        - `directory_id: string`

        - `workos_event_id: string`

        - `idp_connection_type: optional string or null`

      - `FederatedIdentityActor object`

        A federated external workload authenticated via a verified OIDC token.

        Carries the verified issuer, subject, and audience claims from the
        presented JWT.

        - `type: optional "federated_identity_actor"`

          default: federated_identity_actor

        - `issuer: string`

        - `subject: string`

        - `audience: optional array of string`

        - `ip_address: optional string or null`

        - `user_agent: optional string or null`

      - `FederatedActor object`

        An external identity asserted by a trusted provider — a cloud-provider
        gateway or a customer-registered federation issuer — acting without an
        Anthropic-provisioned account or service account.

        - `type: optional "federated_actor"`

          default: federated_actor

        - `provider: Aws or Azure or Gcp or Oidc`

          - `Aws object`

            Asserting party: the AWS account the organization is bound to.

            - `type: optional "aws"`

              default: aws

            - `account_id: string`

            - `signed_principal: string`

              The AWS-signed ARN of the IAM principal that requested the token.

          - `Azure object`

            Asserting party: the Azure subscription the organization is bound to.

            - `type: optional "azure"`

              default: azure

            - `subscription_id: string`

          - `Gcp object`

            Asserting party: the GCP project the organization is bound to.

            - `type: optional "gcp"`

              default: gcp

            - `project_number: string`

          - `Oidc object`

            Asserting party: a customer-registered OIDC federation issuer.

            - `type: optional "oidc"`

              default: oidc

            - `issuer: optional string or null`

              The federation issuer's URL. Null when the presented credential failed verification.

        - `ip_address: optional string or null`

        - `subject: optional string or null`

          The provider's verified identifier for the caller; its form depends on the provider.

        - `user_agent: optional string or null`

      - `AttestedDeviceActor object`

        An attested mobile device authenticated via Apple App Attest.

        - `type: optional "attested_device_actor"`

          default: attested_device_actor

        - `external_client_id: string`

        - `kid_hash: string`

        - `ip_address: optional string or null`

        - `user_agent: optional string or null`

    - `resource_id: string`

      ID of the resource

    - `resource_type: string`

      Type of resource the permission applies to

    - `role_id: string`

      Tagged ID of the role

    - `id: optional string`

      Unique identifier for the activity e.g. 'activity_abcd1234'

    - `created_at: optional string`

      When this activity occurred.

      format: date-time

    - `organization_id: optional string or null`

      Organization ID this activity is associated with

    - `organization_uuid: optional string or null`

      Organization UUID where the activity occurred. Null when the activity is not tied to an organization (for example, login and logout events or calls to the Compliance API).

  - `RbacRolePermissionRemoved object`

    A permission was removed from an RBAC custom role.

    A request records one activity per permission it asks to remove, including
    any the role already lacked, so a retry still leaves a complete audit
    record.

    - `type: optional "rbac_role_permission_removed"`

      default: rbac_role_permission_removed

    - `action: string`

      Action that was permitted on the resource

    - `actor: APIActor or UserActor or UnauthenticatedUserActor or 9 more`

      - `APIActor object`

        - `type: optional "api_actor"`

          default: api_actor

        - `api_key_id: string`

        - `ip_address: string`

        - `user_agent: string`

      - `UserActor object`

        - `type: optional "user_actor"`

          default: user_actor

        - `email_address: string`

          format: email

        - `ip_address: string`

        - `user_agent: string`

        - `user_id: string`

      - `UnauthenticatedUserActor object`

        - `type: optional "unauthenticated_user_actor"`

          default: unauthenticated_user_actor

        - `ip_address: string`

        - `user_agent: string`

        - `unauthenticated_email_address: optional string or null`

          format: email

      - `AnthropicActor object`

        - `type: optional "anthropic_actor"`

          default: anthropic_actor

        - `email_address: optional string or null`

          format: email

      - `SystemActor object`

        Automated background processing performed by Anthropic systems, acting
        without a user or customer credential.

        - `type: optional "system_actor"`

          default: system_actor

        - `service: optional string or null`

          Name of the automated process that performed the action, when known.

      - `AgentActor object`

        An agent acting under its own identity rather than a user's.

        - `type: optional "agent_actor"`

          default: agent_actor

        - `agent_id: string`

          The agent's ID, such as "cagt_01HX...".

      - `AdminAPIKeyActor object`

        - `type: optional "admin_api_key_actor"`

          default: admin_api_key_actor

        - `admin_api_key_id: string`

        - `ip_address: string`

        - `user_agent: string`

      - `ServiceAccountActor object`

        - `type: optional "service_account_actor"`

          default: service_account_actor

        - `ip_address: string`

        - `service_account_id: string`

        - `user_agent: string`

      - `ScimDirectorySyncActor object`

        - `type: optional "scim_directory_sync_actor"`

          default: scim_directory_sync_actor

        - `directory_id: string`

        - `workos_event_id: string`

        - `idp_connection_type: optional string or null`

      - `FederatedIdentityActor object`

        A federated external workload authenticated via a verified OIDC token.

        Carries the verified issuer, subject, and audience claims from the
        presented JWT.

        - `type: optional "federated_identity_actor"`

          default: federated_identity_actor

        - `issuer: string`

        - `subject: string`

        - `audience: optional array of string`

        - `ip_address: optional string or null`

        - `user_agent: optional string or null`

      - `FederatedActor object`

        An external identity asserted by a trusted provider — a cloud-provider
        gateway or a customer-registered federation issuer — acting without an
        Anthropic-provisioned account or service account.

        - `type: optional "federated_actor"`

          default: federated_actor

        - `provider: Aws or Azure or Gcp or Oidc`

          - `Aws object`

            Asserting party: the AWS account the organization is bound to.

            - `type: optional "aws"`

              default: aws

            - `account_id: string`

            - `signed_principal: string`

              The AWS-signed ARN of the IAM principal that requested the token.

          - `Azure object`

            Asserting party: the Azure subscription the organization is bound to.

            - `type: optional "azure"`

              default: azure

            - `subscription_id: string`

          - `Gcp object`

            Asserting party: the GCP project the organization is bound to.

            - `type: optional "gcp"`

              default: gcp

            - `project_number: string`

          - `Oidc object`

            Asserting party: a customer-registered OIDC federation issuer.

            - `type: optional "oidc"`

              default: oidc

            - `issuer: optional string or null`

              The federation issuer's URL. Null when the presented credential failed verification.

        - `ip_address: optional string or null`

        - `subject: optional string or null`

          The provider's verified identifier for the caller; its form depends on the provider.

        - `user_agent: optional string or null`

      - `AttestedDeviceActor object`

        An attested mobile device authenticated via Apple App Attest.

        - `type: optional "attested_device_actor"`

          default: attested_device_actor

        - `external_client_id: string`

        - `kid_hash: string`

        - `ip_address: optional string or null`

        - `user_agent: optional string or null`

    - `resource_id: string`

      ID of the resource

    - `resource_type: string`

      Type of resource the permission applied to

    - `role_id: string`

      Tagged ID of the role

    - `id: optional string`

      Unique identifier for the activity e.g. 'activity_abcd1234'

    - `created_at: optional string`

      When this activity occurred.

      format: date-time

    - `organization_id: optional string or null`

      Organization ID this activity is associated with

    - `organization_uuid: optional string or null`

      Organization UUID where the activity occurred. Null when the activity is not tied to an organization (for example, login and logout events or calls to the Compliance API).

  - `RbacRoleUnassigned object`

    Admin unassigned an RBAC custom role from a principal.

    - `type: optional "rbac_role_unassigned"`

      default: rbac_role_unassigned

    - `actor: APIActor or UserActor or UnauthenticatedUserActor or 9 more`

      - `APIActor object`

        - `type: optional "api_actor"`

          default: api_actor

        - `api_key_id: string`

        - `ip_address: string`

        - `user_agent: string`

      - `UserActor object`

        - `type: optional "user_actor"`

          default: user_actor

        - `email_address: string`

          format: email

        - `ip_address: string`

        - `user_agent: string`

        - `user_id: string`

      - `UnauthenticatedUserActor object`

        - `type: optional "unauthenticated_user_actor"`

          default: unauthenticated_user_actor

        - `ip_address: string`

        - `user_agent: string`

        - `unauthenticated_email_address: optional string or null`

          format: email

      - `AnthropicActor object`

        - `type: optional "anthropic_actor"`

          default: anthropic_actor

        - `email_address: optional string or null`

          format: email

      - `SystemActor object`

        Automated background processing performed by Anthropic systems, acting
        without a user or customer credential.

        - `type: optional "system_actor"`

          default: system_actor

        - `service: optional string or null`

          Name of the automated process that performed the action, when known.

      - `AgentActor object`

        An agent acting under its own identity rather than a user's.

        - `type: optional "agent_actor"`

          default: agent_actor

        - `agent_id: string`

          The agent's ID, such as "cagt_01HX...".

      - `AdminAPIKeyActor object`

        - `type: optional "admin_api_key_actor"`

          default: admin_api_key_actor

        - `admin_api_key_id: string`

        - `ip_address: string`

        - `user_agent: string`

      - `ServiceAccountActor object`

        - `type: optional "service_account_actor"`

          default: service_account_actor

        - `ip_address: string`

        - `service_account_id: string`

        - `user_agent: string`

      - `ScimDirectorySyncActor object`

        - `type: optional "scim_directory_sync_actor"`

          default: scim_directory_sync_actor

        - `directory_id: string`

        - `workos_event_id: string`

        - `idp_connection_type: optional string or null`

      - `FederatedIdentityActor object`

        A federated external workload authenticated via a verified OIDC token.

        Carries the verified issuer, subject, and audience claims from the
        presented JWT.

        - `type: optional "federated_identity_actor"`

          default: federated_identity_actor

        - `issuer: string`

        - `subject: string`

        - `audience: optional array of string`

        - `ip_address: optional string or null`

        - `user_agent: optional string or null`

      - `FederatedActor object`

        An external identity asserted by a trusted provider — a cloud-provider
        gateway or a customer-registered federation issuer — acting without an
        Anthropic-provisioned account or service account.

        - `type: optional "federated_actor"`

          default: federated_actor

        - `provider: Aws or Azure or Gcp or Oidc`

          - `Aws object`

            Asserting party: the AWS account the organization is bound to.

            - `type: optional "aws"`

              default: aws

            - `account_id: string`

            - `signed_principal: string`

              The AWS-signed ARN of the IAM principal that requested the token.

          - `Azure object`

            Asserting party: the Azure subscription the organization is bound to.

            - `type: optional "azure"`

              default: azure

            - `subscription_id: string`

          - `Gcp object`

            Asserting party: the GCP project the organization is bound to.

            - `type: optional "gcp"`

              default: gcp

            - `project_number: string`

          - `Oidc object`

            Asserting party: a customer-registered OIDC federation issuer.

            - `type: optional "oidc"`

              default: oidc

            - `issuer: optional string or null`

              The federation issuer's URL. Null when the presented credential failed verification.

        - `ip_address: optional string or null`

        - `subject: optional string or null`

          The provider's verified identifier for the caller; its form depends on the provider.

        - `user_agent: optional string or null`

      - `AttestedDeviceActor object`

        An attested mobile device authenticated via Apple App Attest.

        - `type: optional "attested_device_actor"`

          default: attested_device_actor

        - `external_client_id: string`

        - `kid_hash: string`

        - `ip_address: optional string or null`

        - `user_agent: optional string or null`

    - `principal_id: string`

      Tagged ID of the principal

    - `principal_type: string`

      Type of principal: account, group, or service_account

    - `role_id: string`

      Tagged ID of the role

    - `id: optional string`

      Unique identifier for the activity e.g. 'activity_abcd1234'

    - `created_at: optional string`

      When this activity occurred.

      format: date-time

    - `organization_id: optional string or null`

      Organization ID this activity is associated with

    - `organization_uuid: optional string or null`

      Organization UUID where the activity occurred. Null when the activity is not tied to an organization (for example, login and logout events or calls to the Compliance API).

  - `RbacRoleUpdated object`

    Admin updated an RBAC custom role.

    - `type: optional "rbac_role_updated"`

      default: rbac_role_updated

    - `actor: APIActor or UserActor or UnauthenticatedUserActor or 9 more`

      - `APIActor object`

        - `type: optional "api_actor"`

          default: api_actor

        - `api_key_id: string`

        - `ip_address: string`

        - `user_agent: string`

      - `UserActor object`

        - `type: optional "user_actor"`

          default: user_actor

        - `email_address: string`

          format: email

        - `ip_address: string`

        - `user_agent: string`

        - `user_id: string`

      - `UnauthenticatedUserActor object`

        - `type: optional "unauthenticated_user_actor"`

          default: unauthenticated_user_actor

        - `ip_address: string`

        - `user_agent: string`

        - `unauthenticated_email_address: optional string or null`

          format: email

      - `AnthropicActor object`

        - `type: optional "anthropic_actor"`

          default: anthropic_actor

        - `email_address: optional string or null`

          format: email

      - `SystemActor object`

        Automated background processing performed by Anthropic systems, acting
        without a user or customer credential.

        - `type: optional "system_actor"`

          default: system_actor

        - `service: optional string or null`

          Name of the automated process that performed the action, when known.

      - `AgentActor object`

        An agent acting under its own identity rather than a user's.

        - `type: optional "agent_actor"`

          default: agent_actor

        - `agent_id: string`

          The agent's ID, such as "cagt_01HX...".

      - `AdminAPIKeyActor object`

        - `type: optional "admin_api_key_actor"`

          default: admin_api_key_actor

        - `admin_api_key_id: string`

        - `ip_address: string`

        - `user_agent: string`

      - `ServiceAccountActor object`

        - `type: optional "service_account_actor"`

          default: service_account_actor

        - `ip_address: string`

        - `service_account_id: string`

        - `user_agent: string`

      - `ScimDirectorySyncActor object`

        - `type: optional "scim_directory_sync_actor"`

          default: scim_directory_sync_actor

        - `directory_id: string`

        - `workos_event_id: string`

        - `idp_connection_type: optional string or null`

      - `FederatedIdentityActor object`

        A federated external workload authenticated via a verified OIDC token.

        Carries the verified issuer, subject, and audience claims from the
        presented JWT.

        - `type: optional "federated_identity_actor"`

          default: federated_identity_actor

        - `issuer: string`

        - `subject: string`

        - `audience: optional array of string`

        - `ip_address: optional string or null`

        - `user_agent: optional string or null`

      - `FederatedActor object`

        An external identity asserted by a trusted provider — a cloud-provider
        gateway or a customer-registered federation issuer — acting without an
        Anthropic-provisioned account or service account.

        - `type: optional "federated_actor"`

          default: federated_actor

        - `provider: Aws or Azure or Gcp or Oidc`

          - `Aws object`

            Asserting party: the AWS account the organization is bound to.

            - `type: optional "aws"`

              default: aws

            - `account_id: string`

            - `signed_principal: string`

              The AWS-signed ARN of the IAM principal that requested the token.

          - `Azure object`

            Asserting party: the Azure subscription the organization is bound to.

            - `type: optional "azure"`

              default: azure

            - `subscription_id: string`

          - `Gcp object`

            Asserting party: the GCP project the organization is bound to.

            - `type: optional "gcp"`

              default: gcp

            - `project_number: string`

          - `Oidc object`

            Asserting party: a customer-registered OIDC federation issuer.

            - `type: optional "oidc"`

              default: oidc

            - `issuer: optional string or null`

              The federation issuer's URL. Null when the presented credential failed verification.

        - `ip_address: optional string or null`

        - `subject: optional string or null`

          The provider's verified identifier for the caller; its form depends on the provider.

        - `user_agent: optional string or null`

      - `AttestedDeviceActor object`

        An attested mobile device authenticated via Apple App Attest.

        - `type: optional "attested_device_actor"`

          default: attested_device_actor

        - `external_client_id: string`

        - `kid_hash: string`

        - `ip_address: optional string or null`

        - `user_agent: optional string or null`

    - `role_id: string`

      Tagged ID of the updated role

    - `id: optional string`

      Unique identifier for the activity e.g. 'activity_abcd1234'

    - `created_at: optional string`

      When this activity occurred.

      format: date-time

    - `organization_id: optional string or null`

      Organization ID this activity is associated with

    - `organization_uuid: optional string or null`

      Organization UUID where the activity occurred. Null when the activity is not tied to an organization (for example, login and logout events or calls to the Compliance API).

  - `RoleAssignmentGranted object`

    Role assignment was granted.

    - `type: optional "role_assignment_granted"`

      default: role_assignment_granted

    - `actor: APIActor or UserActor or UnauthenticatedUserActor or 9 more`

      - `APIActor object`

        - `type: optional "api_actor"`

          default: api_actor

        - `api_key_id: string`

        - `ip_address: string`

        - `user_agent: string`

      - `UserActor object`

        - `type: optional "user_actor"`

          default: user_actor

        - `email_address: string`

          format: email

        - `ip_address: string`

        - `user_agent: string`

        - `user_id: string`

      - `UnauthenticatedUserActor object`

        - `type: optional "unauthenticated_user_actor"`

          default: unauthenticated_user_actor

        - `ip_address: string`

        - `user_agent: string`

        - `unauthenticated_email_address: optional string or null`

          format: email

      - `AnthropicActor object`

        - `type: optional "anthropic_actor"`

          default: anthropic_actor

        - `email_address: optional string or null`

          format: email

      - `SystemActor object`

        Automated background processing performed by Anthropic systems, acting
        without a user or customer credential.

        - `type: optional "system_actor"`

          default: system_actor

        - `service: optional string or null`

          Name of the automated process that performed the action, when known.

      - `AgentActor object`

        An agent acting under its own identity rather than a user's.

        - `type: optional "agent_actor"`

          default: agent_actor

        - `agent_id: string`

          The agent's ID, such as "cagt_01HX...".

      - `AdminAPIKeyActor object`

        - `type: optional "admin_api_key_actor"`

          default: admin_api_key_actor

        - `admin_api_key_id: string`

        - `ip_address: string`

        - `user_agent: string`

      - `ServiceAccountActor object`

        - `type: optional "service_account_actor"`

          default: service_account_actor

        - `ip_address: string`

        - `service_account_id: string`

        - `user_agent: string`

      - `ScimDirectorySyncActor object`

        - `type: optional "scim_directory_sync_actor"`

          default: scim_directory_sync_actor

        - `directory_id: string`

        - `workos_event_id: string`

        - `idp_connection_type: optional string or null`

      - `FederatedIdentityActor object`

        A federated external workload authenticated via a verified OIDC token.

        Carries the verified issuer, subject, and audience claims from the
        presented JWT.

        - `type: optional "federated_identity_actor"`

          default: federated_identity_actor

        - `issuer: string`

        - `subject: string`

        - `audience: optional array of string`

        - `ip_address: optional string or null`

        - `user_agent: optional string or null`

      - `FederatedActor object`

        An external identity asserted by a trusted provider — a cloud-provider
        gateway or a customer-registered federation issuer — acting without an
        Anthropic-provisioned account or service account.

        - `type: optional "federated_actor"`

          default: federated_actor

        - `provider: Aws or Azure or Gcp or Oidc`

          - `Aws object`

            Asserting party: the AWS account the organization is bound to.

            - `type: optional "aws"`

              default: aws

            - `account_id: string`

            - `signed_principal: string`

              The AWS-signed ARN of the IAM principal that requested the token.

          - `Azure object`

            Asserting party: the Azure subscription the organization is bound to.

            - `type: optional "azure"`

              default: azure

            - `subscription_id: string`

          - `Gcp object`

            Asserting party: the GCP project the organization is bound to.

            - `type: optional "gcp"`

              default: gcp

            - `project_number: string`

          - `Oidc object`

            Asserting party: a customer-registered OIDC federation issuer.

            - `type: optional "oidc"`

              default: oidc

            - `issuer: optional string or null`

              The federation issuer's URL. Null when the presented credential failed verification.

        - `ip_address: optional string or null`

        - `subject: optional string or null`

          The provider's verified identifier for the caller; its form depends on the provider.

        - `user_agent: optional string or null`

      - `AttestedDeviceActor object`

        An attested mobile device authenticated via Apple App Attest.

        - `type: optional "attested_device_actor"`

          default: attested_device_actor

        - `external_client_id: string`

        - `kid_hash: string`

        - `ip_address: optional string or null`

        - `user_agent: optional string or null`

    - `id: optional string`

      Unique identifier for the activity e.g. 'activity_abcd1234'

    - `basis: optional string or null`

      Why the role was granted automatically rather than by someone sharing the resource. For example, "meeting_invitee" is a person invited to a meeting, where the project holds that meeting's Claude Meetings notes, "meeting_owner" is the member for whom such a project was created, "meeting_sender" is the member whose request or Auto-join setting created such a project for someone else, and "desktop_project_move" is the owner of a local project that Claude Desktop moved to their Claude account as a private project. Absent otherwise, for example on a direct share or for the owner of any other new project. Automatic grants recorded before this field existed (September 2026), and moves recorded before this value existed (November 2026), also omit it.

    - `created_at: optional string`

      When this activity occurred.

      format: date-time

    - `organization_id: optional string or null`

      Organization ID this activity is associated with

    - `organization_uuid: optional string or null`

      Organization UUID where the activity occurred. Null when the activity is not tied to an organization (for example, login and logout events or calls to the Compliance API).

    - `resource_id: optional string or null`

      ID of the resource the role is on.

    - `resource_type: optional string or null`

      What kind of resource the role is on, for example "chat_project", "skill", or "plugin".

    - `role: optional string or null`

      The role that was granted, for example "skill:viewer" or "plugin:viewer".

    - `target_email: optional string or null`

      Email address of the person who received the role when they are an invitee identified by email address or an account outside the organization; absent or null for members and groups.

    - `target_id: optional string or null`

      ID of the grantee: a user ID for a member or for an account outside the organization, a group ID for a group, the organization ID for an organization-wide grant, or an opaque "email:" key for an invitee identified only by email address.

    - `target_type: optional string or null`

      What kind of grantee received the role, for example "organization_member", "group", "organization", "account" (an account outside the organization), or "email" (an invitee identified by email address).

  - `RoleAssignmentRevoked object`

    Role assignment was revoked.

    - `type: optional "role_assignment_revoked"`

      default: role_assignment_revoked

    - `actor: APIActor or UserActor or UnauthenticatedUserActor or 9 more`

      - `APIActor object`

        - `type: optional "api_actor"`

          default: api_actor

        - `api_key_id: string`

        - `ip_address: string`

        - `user_agent: string`

      - `UserActor object`

        - `type: optional "user_actor"`

          default: user_actor

        - `email_address: string`

          format: email

        - `ip_address: string`

        - `user_agent: string`

        - `user_id: string`

      - `UnauthenticatedUserActor object`

        - `type: optional "unauthenticated_user_actor"`

          default: unauthenticated_user_actor

        - `ip_address: string`

        - `user_agent: string`

        - `unauthenticated_email_address: optional string or null`

          format: email

      - `AnthropicActor object`

        - `type: optional "anthropic_actor"`

          default: anthropic_actor

        - `email_address: optional string or null`

          format: email

      - `SystemActor object`

        Automated background processing performed by Anthropic systems, acting
        without a user or customer credential.

        - `type: optional "system_actor"`

          default: system_actor

        - `service: optional string or null`

          Name of the automated process that performed the action, when known.

      - `AgentActor object`

        An agent acting under its own identity rather than a user's.

        - `type: optional "agent_actor"`

          default: agent_actor

        - `agent_id: string`

          The agent's ID, such as "cagt_01HX...".

      - `AdminAPIKeyActor object`

        - `type: optional "admin_api_key_actor"`

          default: admin_api_key_actor

        - `admin_api_key_id: string`

        - `ip_address: string`

        - `user_agent: string`

      - `ServiceAccountActor object`

        - `type: optional "service_account_actor"`

          default: service_account_actor

        - `ip_address: string`

        - `service_account_id: string`

        - `user_agent: string`

      - `ScimDirectorySyncActor object`

        - `type: optional "scim_directory_sync_actor"`

          default: scim_directory_sync_actor

        - `directory_id: string`

        - `workos_event_id: string`

        - `idp_connection_type: optional string or null`

      - `FederatedIdentityActor object`

        A federated external workload authenticated via a verified OIDC token.

        Carries the verified issuer, subject, and audience claims from the
        presented JWT.

        - `type: optional "federated_identity_actor"`

          default: federated_identity_actor

        - `issuer: string`

        - `subject: string`

        - `audience: optional array of string`

        - `ip_address: optional string or null`

        - `user_agent: optional string or null`

      - `FederatedActor object`

        An external identity asserted by a trusted provider — a cloud-provider
        gateway or a customer-registered federation issuer — acting without an
        Anthropic-provisioned account or service account.

        - `type: optional "federated_actor"`

          default: federated_actor

        - `provider: Aws or Azure or Gcp or Oidc`

          - `Aws object`

            Asserting party: the AWS account the organization is bound to.

            - `type: optional "aws"`

              default: aws

            - `account_id: string`

            - `signed_principal: string`

              The AWS-signed ARN of the IAM principal that requested the token.

          - `Azure object`

            Asserting party: the Azure subscription the organization is bound to.

            - `type: optional "azure"`

              default: azure

            - `subscription_id: string`

          - `Gcp object`

            Asserting party: the GCP project the organization is bound to.

            - `type: optional "gcp"`

              default: gcp

            - `project_number: string`

          - `Oidc object`

            Asserting party: a customer-registered OIDC federation issuer.

            - `type: optional "oidc"`

              default: oidc

            - `issuer: optional string or null`

              The federation issuer's URL. Null when the presented credential failed verification.

        - `ip_address: optional string or null`

        - `subject: optional string or null`

          The provider's verified identifier for the caller; its form depends on the provider.

        - `user_agent: optional string or null`

      - `AttestedDeviceActor object`

        An attested mobile device authenticated via Apple App Attest.

        - `type: optional "attested_device_actor"`

          default: attested_device_actor

        - `external_client_id: string`

        - `kid_hash: string`

        - `ip_address: optional string or null`

        - `user_agent: optional string or null`

    - `id: optional string`

      Unique identifier for the activity e.g. 'activity_abcd1234'

    - `created_at: optional string`

      When this activity occurred.

      format: date-time

    - `organization_id: optional string or null`

      Organization ID this activity is associated with

    - `organization_uuid: optional string or null`

      Organization UUID where the activity occurred. Null when the activity is not tied to an organization (for example, login and logout events or calls to the Compliance API).

    - `resource_id: optional string or null`

      ID of the resource the role was on.

    - `resource_type: optional string or null`

      What kind of resource the role was on, for example "chat_project", "skill", or "plugin".

    - `role: optional string or null`

      The role that was revoked, for example "skill:viewer" or "plugin:viewer".

    - `target_email: optional string or null`

      Email address of the person who held the role when they are an invitee identified by email address or an account outside the organization; absent or null for members and groups.

    - `target_id: optional string or null`

      ID of the grantee that held the role: a user ID for a member or for an account outside the organization, a group ID for a group, the organization ID for an organization-wide grant, or an opaque "email:" key for an invitee identified only by email address.

    - `target_type: optional string or null`

      What kind of grantee held the role, for example "organization_member", "group", "organization", "account" (an account outside the organization), or "email" (an invitee identified by email address).

  - `SSOLoginFailed object`

    An SSO sign-in attempt failed.

    - `type: optional "sso_login_failed"`

      default: sso_login_failed

    - `actor: APIActor or UserActor or UnauthenticatedUserActor or 9 more`

      - `APIActor object`

        - `type: optional "api_actor"`

          default: api_actor

        - `api_key_id: string`

        - `ip_address: string`

        - `user_agent: string`

      - `UserActor object`

        - `type: optional "user_actor"`

          default: user_actor

        - `email_address: string`

          format: email

        - `ip_address: string`

        - `user_agent: string`

        - `user_id: string`

      - `UnauthenticatedUserActor object`

        - `type: optional "unauthenticated_user_actor"`

          default: unauthenticated_user_actor

        - `ip_address: string`

        - `user_agent: string`

        - `unauthenticated_email_address: optional string or null`

          format: email

      - `AnthropicActor object`

        - `type: optional "anthropic_actor"`

          default: anthropic_actor

        - `email_address: optional string or null`

          format: email

      - `SystemActor object`

        Automated background processing performed by Anthropic systems, acting
        without a user or customer credential.

        - `type: optional "system_actor"`

          default: system_actor

        - `service: optional string or null`

          Name of the automated process that performed the action, when known.

      - `AgentActor object`

        An agent acting under its own identity rather than a user's.

        - `type: optional "agent_actor"`

          default: agent_actor

        - `agent_id: string`

          The agent's ID, such as "cagt_01HX...".

      - `AdminAPIKeyActor object`

        - `type: optional "admin_api_key_actor"`

          default: admin_api_key_actor

        - `admin_api_key_id: string`

        - `ip_address: string`

        - `user_agent: string`

      - `ServiceAccountActor object`

        - `type: optional "service_account_actor"`

          default: service_account_actor

        - `ip_address: string`

        - `service_account_id: string`

        - `user_agent: string`

      - `ScimDirectorySyncActor object`

        - `type: optional "scim_directory_sync_actor"`

          default: scim_directory_sync_actor

        - `directory_id: string`

        - `workos_event_id: string`

        - `idp_connection_type: optional string or null`

      - `FederatedIdentityActor object`

        A federated external workload authenticated via a verified OIDC token.

        Carries the verified issuer, subject, and audience claims from the
        presented JWT.

        - `type: optional "federated_identity_actor"`

          default: federated_identity_actor

        - `issuer: string`

        - `subject: string`

        - `audience: optional array of string`

        - `ip_address: optional string or null`

        - `user_agent: optional string or null`

      - `FederatedActor object`

        An external identity asserted by a trusted provider — a cloud-provider
        gateway or a customer-registered federation issuer — acting without an
        Anthropic-provisioned account or service account.

        - `type: optional "federated_actor"`

          default: federated_actor

        - `provider: Aws or Azure or Gcp or Oidc`

          - `Aws object`

            Asserting party: the AWS account the organization is bound to.

            - `type: optional "aws"`

              default: aws

            - `account_id: string`

            - `signed_principal: string`

              The AWS-signed ARN of the IAM principal that requested the token.

          - `Azure object`

            Asserting party: the Azure subscription the organization is bound to.

            - `type: optional "azure"`

              default: azure

            - `subscription_id: string`

          - `Gcp object`

            Asserting party: the GCP project the organization is bound to.

            - `type: optional "gcp"`

              default: gcp

            - `project_number: string`

          - `Oidc object`

            Asserting party: a customer-registered OIDC federation issuer.

            - `type: optional "oidc"`

              default: oidc

            - `issuer: optional string or null`

              The federation issuer's URL. Null when the presented credential failed verification.

        - `ip_address: optional string or null`

        - `subject: optional string or null`

          The provider's verified identifier for the caller; its form depends on the provider.

        - `user_agent: optional string or null`

      - `AttestedDeviceActor object`

        An attested mobile device authenticated via Apple App Attest.

        - `type: optional "attested_device_actor"`

          default: attested_device_actor

        - `external_client_id: string`

        - `kid_hash: string`

        - `ip_address: optional string or null`

        - `user_agent: optional string or null`

    - `id: optional string`

      Unique identifier for the activity e.g. 'activity_abcd1234'

    - `created_at: optional string`

      When this activity occurred.

      format: date-time

    - `idp_connection_id: optional string or null`

      Identifies the identity provider connection the sign-in came through. `null` or absent when the sign-in was not matched to one of the parent organization's identity provider connections. Absent on activities recorded before this field was introduced.

    - `organization_id: optional string or null`

      Organization ID this activity is associated with

    - `organization_uuid: optional string or null`

      Organization UUID where the activity occurred. Null when the activity is not tied to an organization (for example, login and logout events or calls to the Compliance API).

  - `SSOLoginInitiated object`

    A user started an SSO sign-in flow.

    - `type: optional "sso_login_initiated"`

      default: sso_login_initiated

    - `actor: APIActor or UserActor or UnauthenticatedUserActor or 9 more`

      - `APIActor object`

        - `type: optional "api_actor"`

          default: api_actor

        - `api_key_id: string`

        - `ip_address: string`

        - `user_agent: string`

      - `UserActor object`

        - `type: optional "user_actor"`

          default: user_actor

        - `email_address: string`

          format: email

        - `ip_address: string`

        - `user_agent: string`

        - `user_id: string`

      - `UnauthenticatedUserActor object`

        - `type: optional "unauthenticated_user_actor"`

          default: unauthenticated_user_actor

        - `ip_address: string`

        - `user_agent: string`

        - `unauthenticated_email_address: optional string or null`

          format: email

      - `AnthropicActor object`

        - `type: optional "anthropic_actor"`

          default: anthropic_actor

        - `email_address: optional string or null`

          format: email

      - `SystemActor object`

        Automated background processing performed by Anthropic systems, acting
        without a user or customer credential.

        - `type: optional "system_actor"`

          default: system_actor

        - `service: optional string or null`

          Name of the automated process that performed the action, when known.

      - `AgentActor object`

        An agent acting under its own identity rather than a user's.

        - `type: optional "agent_actor"`

          default: agent_actor

        - `agent_id: string`

          The agent's ID, such as "cagt_01HX...".

      - `AdminAPIKeyActor object`

        - `type: optional "admin_api_key_actor"`

          default: admin_api_key_actor

        - `admin_api_key_id: string`

        - `ip_address: string`

        - `user_agent: string`

      - `ServiceAccountActor object`

        - `type: optional "service_account_actor"`

          default: service_account_actor

        - `ip_address: string`

        - `service_account_id: string`

        - `user_agent: string`

      - `ScimDirectorySyncActor object`

        - `type: optional "scim_directory_sync_actor"`

          default: scim_directory_sync_actor

        - `directory_id: string`

        - `workos_event_id: string`

        - `idp_connection_type: optional string or null`

      - `FederatedIdentityActor object`

        A federated external workload authenticated via a verified OIDC token.

        Carries the verified issuer, subject, and audience claims from the
        presented JWT.

        - `type: optional "federated_identity_actor"`

          default: federated_identity_actor

        - `issuer: string`

        - `subject: string`

        - `audience: optional array of string`

        - `ip_address: optional string or null`

        - `user_agent: optional string or null`

      - `FederatedActor object`

        An external identity asserted by a trusted provider — a cloud-provider
        gateway or a customer-registered federation issuer — acting without an
        Anthropic-provisioned account or service account.

        - `type: optional "federated_actor"`

          default: federated_actor

        - `provider: Aws or Azure or Gcp or Oidc`

          - `Aws object`

            Asserting party: the AWS account the organization is bound to.

            - `type: optional "aws"`

              default: aws

            - `account_id: string`

            - `signed_principal: string`

              The AWS-signed ARN of the IAM principal that requested the token.

          - `Azure object`

            Asserting party: the Azure subscription the organization is bound to.

            - `type: optional "azure"`

              default: azure

            - `subscription_id: string`

          - `Gcp object`

            Asserting party: the GCP project the organization is bound to.

            - `type: optional "gcp"`

              default: gcp

            - `project_number: string`

          - `Oidc object`

            Asserting party: a customer-registered OIDC federation issuer.

            - `type: optional "oidc"`

              default: oidc

            - `issuer: optional string or null`

              The federation issuer's URL. Null when the presented credential failed verification.

        - `ip_address: optional string or null`

        - `subject: optional string or null`

          The provider's verified identifier for the caller; its form depends on the provider.

        - `user_agent: optional string or null`

      - `AttestedDeviceActor object`

        An attested mobile device authenticated via Apple App Attest.

        - `type: optional "attested_device_actor"`

          default: attested_device_actor

        - `external_client_id: string`

        - `kid_hash: string`

        - `ip_address: optional string or null`

        - `user_agent: optional string or null`

    - `id: optional string`

      Unique identifier for the activity e.g. 'activity_abcd1234'

    - `created_at: optional string`

      When this activity occurred.

      format: date-time

    - `idp_connection_id: optional string or null`

      Identifies the identity provider connection the user was sent to. `null` or absent when the user was not sent to a single connection, for example when they choose one on the next page. Absent on activities recorded before this field was introduced.

    - `organization_id: optional string or null`

      Organization ID this activity is associated with

    - `organization_uuid: optional string or null`

      Organization UUID where the activity occurred. Null when the activity is not tied to an organization (for example, login and logout events or calls to the Compliance API).

  - `SSOLoginSucceeded object`

    A user successfully signed in with SSO.

    - `type: optional "sso_login_succeeded"`

      default: sso_login_succeeded

    - `actor: APIActor or UserActor or UnauthenticatedUserActor or 9 more`

      - `APIActor object`

        - `type: optional "api_actor"`

          default: api_actor

        - `api_key_id: string`

        - `ip_address: string`

        - `user_agent: string`

      - `UserActor object`

        - `type: optional "user_actor"`

          default: user_actor

        - `email_address: string`

          format: email

        - `ip_address: string`

        - `user_agent: string`

        - `user_id: string`

      - `UnauthenticatedUserActor object`

        - `type: optional "unauthenticated_user_actor"`

          default: unauthenticated_user_actor

        - `ip_address: string`

        - `user_agent: string`

        - `unauthenticated_email_address: optional string or null`

          format: email

      - `AnthropicActor object`

        - `type: optional "anthropic_actor"`

          default: anthropic_actor

        - `email_address: optional string or null`

          format: email

      - `SystemActor object`

        Automated background processing performed by Anthropic systems, acting
        without a user or customer credential.

        - `type: optional "system_actor"`

          default: system_actor

        - `service: optional string or null`

          Name of the automated process that performed the action, when known.

      - `AgentActor object`

        An agent acting under its own identity rather than a user's.

        - `type: optional "agent_actor"`

          default: agent_actor

        - `agent_id: string`

          The agent's ID, such as "cagt_01HX...".

      - `AdminAPIKeyActor object`

        - `type: optional "admin_api_key_actor"`

          default: admin_api_key_actor

        - `admin_api_key_id: string`

        - `ip_address: string`

        - `user_agent: string`

      - `ServiceAccountActor object`

        - `type: optional "service_account_actor"`

          default: service_account_actor

        - `ip_address: string`

        - `service_account_id: string`

        - `user_agent: string`

      - `ScimDirectorySyncActor object`

        - `type: optional "scim_directory_sync_actor"`

          default: scim_directory_sync_actor

        - `directory_id: string`

        - `workos_event_id: string`

        - `idp_connection_type: optional string or null`

      - `FederatedIdentityActor object`

        A federated external workload authenticated via a verified OIDC token.

        Carries the verified issuer, subject, and audience claims from the
        presented JWT.

        - `type: optional "federated_identity_actor"`

          default: federated_identity_actor

        - `issuer: string`

        - `subject: string`

        - `audience: optional array of string`

        - `ip_address: optional string or null`

        - `user_agent: optional string or null`

      - `FederatedActor object`

        An external identity asserted by a trusted provider — a cloud-provider
        gateway or a customer-registered federation issuer — acting without an
        Anthropic-provisioned account or service account.

        - `type: optional "federated_actor"`

          default: federated_actor

        - `provider: Aws or Azure or Gcp or Oidc`

          - `Aws object`

            Asserting party: the AWS account the organization is bound to.

            - `type: optional "aws"`

              default: aws

            - `account_id: string`

            - `signed_principal: string`

              The AWS-signed ARN of the IAM principal that requested the token.

          - `Azure object`

            Asserting party: the Azure subscription the organization is bound to.

            - `type: optional "azure"`

              default: azure

            - `subscription_id: string`

          - `Gcp object`

            Asserting party: the GCP project the organization is bound to.

            - `type: optional "gcp"`

              default: gcp

            - `project_number: string`

          - `Oidc object`

            Asserting party: a customer-registered OIDC federation issuer.

            - `type: optional "oidc"`

              default: oidc

            - `issuer: optional string or null`

              The federation issuer's URL. Null when the presented credential failed verification.

        - `ip_address: optional string or null`

        - `subject: optional string or null`

          The provider's verified identifier for the caller; its form depends on the provider.

        - `user_agent: optional string or null`

      - `AttestedDeviceActor object`

        An attested mobile device authenticated via Apple App Attest.

        - `type: optional "attested_device_actor"`

          default: attested_device_actor

        - `external_client_id: string`

        - `kid_hash: string`

        - `ip_address: optional string or null`

        - `user_agent: optional string or null`

    - `id: optional string`

      Unique identifier for the activity e.g. 'activity_abcd1234'

    - `auth_method: optional "sso" or "unspecified" or null`

      The method the user used to authenticate. May be absent on activities recorded before this field was introduced.

      - `"sso"`

      - `"unspecified"`

    - `created_at: optional string`

      When this activity occurred.

      format: date-time

    - `idp_connection_id: optional string or null`

      Identifies the identity provider connection the user signed in through. `null` or absent when the sign-in was not matched to one of the parent organization's identity provider connections. Absent on activities recorded before this field was introduced.

    - `mfa_method: optional "not_used" or "unspecified" or null`

      The second authentication factor performed during this login, if any. `null` when the second-factor status is not recorded on this event — for example, when authentication was delegated to an external identity provider and any second factor is not visible to Anthropic, or when this event is one step of a multistep login whose MFA is reported on another activity. May be absent on activities recorded before this field was introduced.

      - `"not_used"`

      - `"unspecified"`

    - `organization_id: optional string or null`

      Organization ID this activity is associated with

    - `organization_uuid: optional string or null`

      Organization UUID where the activity occurred. Null when the activity is not tied to an organization (for example, login and logout events or calls to the Compliance API).

  - `SSOSecondFactorMagicLink object`

    SSO second factor magic link was used.

    - `type: optional "sso_second_factor_magic_link"`

      default: sso_second_factor_magic_link

    - `actor: APIActor or UserActor or UnauthenticatedUserActor or 9 more`

      - `APIActor object`

        - `type: optional "api_actor"`

          default: api_actor

        - `api_key_id: string`

        - `ip_address: string`

        - `user_agent: string`

      - `UserActor object`

        - `type: optional "user_actor"`

          default: user_actor

        - `email_address: string`

          format: email

        - `ip_address: string`

        - `user_agent: string`

        - `user_id: string`

      - `UnauthenticatedUserActor object`

        - `type: optional "unauthenticated_user_actor"`

          default: unauthenticated_user_actor

        - `ip_address: string`

        - `user_agent: string`

        - `unauthenticated_email_address: optional string or null`

          format: email

      - `AnthropicActor object`

        - `type: optional "anthropic_actor"`

          default: anthropic_actor

        - `email_address: optional string or null`

          format: email

      - `SystemActor object`

        Automated background processing performed by Anthropic systems, acting
        without a user or customer credential.

        - `type: optional "system_actor"`

          default: system_actor

        - `service: optional string or null`

          Name of the automated process that performed the action, when known.

      - `AgentActor object`

        An agent acting under its own identity rather than a user's.

        - `type: optional "agent_actor"`

          default: agent_actor

        - `agent_id: string`

          The agent's ID, such as "cagt_01HX...".

      - `AdminAPIKeyActor object`

        - `type: optional "admin_api_key_actor"`

          default: admin_api_key_actor

        - `admin_api_key_id: string`

        - `ip_address: string`

        - `user_agent: string`

      - `ServiceAccountActor object`

        - `type: optional "service_account_actor"`

          default: service_account_actor

        - `ip_address: string`

        - `service_account_id: string`

        - `user_agent: string`

      - `ScimDirectorySyncActor object`

        - `type: optional "scim_directory_sync_actor"`

          default: scim_directory_sync_actor

        - `directory_id: string`

        - `workos_event_id: string`

        - `idp_connection_type: optional string or null`

      - `FederatedIdentityActor object`

        A federated external workload authenticated via a verified OIDC token.

        Carries the verified issuer, subject, and audience claims from the
        presented JWT.

        - `type: optional "federated_identity_actor"`

          default: federated_identity_actor

        - `issuer: string`

        - `subject: string`

        - `audience: optional array of string`

        - `ip_address: optional string or null`

        - `user_agent: optional string or null`

      - `FederatedActor object`

        An external identity asserted by a trusted provider — a cloud-provider
        gateway or a customer-registered federation issuer — acting without an
        Anthropic-provisioned account or service account.

        - `type: optional "federated_actor"`

          default: federated_actor

        - `provider: Aws or Azure or Gcp or Oidc`

          - `Aws object`

            Asserting party: the AWS account the organization is bound to.

            - `type: optional "aws"`

              default: aws

            - `account_id: string`

            - `signed_principal: string`

              The AWS-signed ARN of the IAM principal that requested the token.

          - `Azure object`

            Asserting party: the Azure subscription the organization is bound to.

            - `type: optional "azure"`

              default: azure

            - `subscription_id: string`

          - `Gcp object`

            Asserting party: the GCP project the organization is bound to.

            - `type: optional "gcp"`

              default: gcp

            - `project_number: string`

          - `Oidc object`

            Asserting party: a customer-registered OIDC federation issuer.

            - `type: optional "oidc"`

              default: oidc

            - `issuer: optional string or null`

              The federation issuer's URL. Null when the presented credential failed verification.

        - `ip_address: optional string or null`

        - `subject: optional string or null`

          The provider's verified identifier for the caller; its form depends on the provider.

        - `user_agent: optional string or null`

      - `AttestedDeviceActor object`

        An attested mobile device authenticated via Apple App Attest.

        - `type: optional "attested_device_actor"`

          default: attested_device_actor

        - `external_client_id: string`

        - `kid_hash: string`

        - `ip_address: optional string or null`

        - `user_agent: optional string or null`

    - `id: optional string`

      Unique identifier for the activity e.g. 'activity_abcd1234'

    - `created_at: optional string`

      When this activity occurred.

      format: date-time

    - `organization_id: optional string or null`

      Organization ID this activity is associated with

    - `organization_uuid: optional string or null`

      Organization UUID where the activity occurred. Null when the activity is not tied to an organization (for example, login and logout events or calls to the Compliance API).

  - `ScimUserCreated object`

    A SCIM user was provisioned.

    - `type: optional "scim_user_created"`

      default: scim_user_created

    - `actor: APIActor or UserActor or UnauthenticatedUserActor or 9 more`

      - `APIActor object`

        - `type: optional "api_actor"`

          default: api_actor

        - `api_key_id: string`

        - `ip_address: string`

        - `user_agent: string`

      - `UserActor object`

        - `type: optional "user_actor"`

          default: user_actor

        - `email_address: string`

          format: email

        - `ip_address: string`

        - `user_agent: string`

        - `user_id: string`

      - `UnauthenticatedUserActor object`

        - `type: optional "unauthenticated_user_actor"`

          default: unauthenticated_user_actor

        - `ip_address: string`

        - `user_agent: string`

        - `unauthenticated_email_address: optional string or null`

          format: email

      - `AnthropicActor object`

        - `type: optional "anthropic_actor"`

          default: anthropic_actor

        - `email_address: optional string or null`

          format: email

      - `SystemActor object`

        Automated background processing performed by Anthropic systems, acting
        without a user or customer credential.

        - `type: optional "system_actor"`

          default: system_actor

        - `service: optional string or null`

          Name of the automated process that performed the action, when known.

      - `AgentActor object`

        An agent acting under its own identity rather than a user's.

        - `type: optional "agent_actor"`

          default: agent_actor

        - `agent_id: string`

          The agent's ID, such as "cagt_01HX...".

      - `AdminAPIKeyActor object`

        - `type: optional "admin_api_key_actor"`

          default: admin_api_key_actor

        - `admin_api_key_id: string`

        - `ip_address: string`

        - `user_agent: string`

      - `ServiceAccountActor object`

        - `type: optional "service_account_actor"`

          default: service_account_actor

        - `ip_address: string`

        - `service_account_id: string`

        - `user_agent: string`

      - `ScimDirectorySyncActor object`

        - `type: optional "scim_directory_sync_actor"`

          default: scim_directory_sync_actor

        - `directory_id: string`

        - `workos_event_id: string`

        - `idp_connection_type: optional string or null`

      - `FederatedIdentityActor object`

        A federated external workload authenticated via a verified OIDC token.

        Carries the verified issuer, subject, and audience claims from the
        presented JWT.

        - `type: optional "federated_identity_actor"`

          default: federated_identity_actor

        - `issuer: string`

        - `subject: string`

        - `audience: optional array of string`

        - `ip_address: optional string or null`

        - `user_agent: optional string or null`

      - `FederatedActor object`

        An external identity asserted by a trusted provider — a cloud-provider
        gateway or a customer-registered federation issuer — acting without an
        Anthropic-provisioned account or service account.

        - `type: optional "federated_actor"`

          default: federated_actor

        - `provider: Aws or Azure or Gcp or Oidc`

          - `Aws object`

            Asserting party: the AWS account the organization is bound to.

            - `type: optional "aws"`

              default: aws

            - `account_id: string`

            - `signed_principal: string`

              The AWS-signed ARN of the IAM principal that requested the token.

          - `Azure object`

            Asserting party: the Azure subscription the organization is bound to.

            - `type: optional "azure"`

              default: azure

            - `subscription_id: string`

          - `Gcp object`

            Asserting party: the GCP project the organization is bound to.

            - `type: optional "gcp"`

              default: gcp

            - `project_number: string`

          - `Oidc object`

            Asserting party: a customer-registered OIDC federation issuer.

            - `type: optional "oidc"`

              default: oidc

            - `issuer: optional string or null`

              The federation issuer's URL. Null when the presented credential failed verification.

        - `ip_address: optional string or null`

        - `subject: optional string or null`

          The provider's verified identifier for the caller; its form depends on the provider.

        - `user_agent: optional string or null`

      - `AttestedDeviceActor object`

        An attested mobile device authenticated via Apple App Attest.

        - `type: optional "attested_device_actor"`

          default: attested_device_actor

        - `external_client_id: string`

        - `kid_hash: string`

        - `ip_address: optional string or null`

        - `user_agent: optional string or null`

    - `user_id: string`

    - `id: optional string`

      Unique identifier for the activity e.g. 'activity_abcd1234'

    - `created_at: optional string`

      When this activity occurred.

      format: date-time

    - `organization_id: optional string or null`

      Organization ID this activity is associated with

    - `organization_uuid: optional string or null`

      Organization UUID where the activity occurred. Null when the activity is not tied to an organization (for example, login and logout events or calls to the Compliance API).

  - `ScimUserDeleted object`

    A SCIM user was deleted.

    - `type: optional "scim_user_deleted"`

      default: scim_user_deleted

    - `actor: APIActor or UserActor or UnauthenticatedUserActor or 9 more`

      - `APIActor object`

        - `type: optional "api_actor"`

          default: api_actor

        - `api_key_id: string`

        - `ip_address: string`

        - `user_agent: string`

      - `UserActor object`

        - `type: optional "user_actor"`

          default: user_actor

        - `email_address: string`

          format: email

        - `ip_address: string`

        - `user_agent: string`

        - `user_id: string`

      - `UnauthenticatedUserActor object`

        - `type: optional "unauthenticated_user_actor"`

          default: unauthenticated_user_actor

        - `ip_address: string`

        - `user_agent: string`

        - `unauthenticated_email_address: optional string or null`

          format: email

      - `AnthropicActor object`

        - `type: optional "anthropic_actor"`

          default: anthropic_actor

        - `email_address: optional string or null`

          format: email

      - `SystemActor object`

        Automated background processing performed by Anthropic systems, acting
        without a user or customer credential.

        - `type: optional "system_actor"`

          default: system_actor

        - `service: optional string or null`

          Name of the automated process that performed the action, when known.

      - `AgentActor object`

        An agent acting under its own identity rather than a user's.

        - `type: optional "agent_actor"`

          default: agent_actor

        - `agent_id: string`

          The agent's ID, such as "cagt_01HX...".

      - `AdminAPIKeyActor object`

        - `type: optional "admin_api_key_actor"`

          default: admin_api_key_actor

        - `admin_api_key_id: string`

        - `ip_address: string`

        - `user_agent: string`

      - `ServiceAccountActor object`

        - `type: optional "service_account_actor"`

          default: service_account_actor

        - `ip_address: string`

        - `service_account_id: string`

        - `user_agent: string`

      - `ScimDirectorySyncActor object`

        - `type: optional "scim_directory_sync_actor"`

          default: scim_directory_sync_actor

        - `directory_id: string`

        - `workos_event_id: string`

        - `idp_connection_type: optional string or null`

      - `FederatedIdentityActor object`

        A federated external workload authenticated via a verified OIDC token.

        Carries the verified issuer, subject, and audience claims from the
        presented JWT.

        - `type: optional "federated_identity_actor"`

          default: federated_identity_actor

        - `issuer: string`

        - `subject: string`

        - `audience: optional array of string`

        - `ip_address: optional string or null`

        - `user_agent: optional string or null`

      - `FederatedActor object`

        An external identity asserted by a trusted provider — a cloud-provider
        gateway or a customer-registered federation issuer — acting without an
        Anthropic-provisioned account or service account.

        - `type: optional "federated_actor"`

          default: federated_actor

        - `provider: Aws or Azure or Gcp or Oidc`

          - `Aws object`

            Asserting party: the AWS account the organization is bound to.

            - `type: optional "aws"`

              default: aws

            - `account_id: string`

            - `signed_principal: string`

              The AWS-signed ARN of the IAM principal that requested the token.

          - `Azure object`

            Asserting party: the Azure subscription the organization is bound to.

            - `type: optional "azure"`

              default: azure

            - `subscription_id: string`

          - `Gcp object`

            Asserting party: the GCP project the organization is bound to.

            - `type: optional "gcp"`

              default: gcp

            - `project_number: string`

          - `Oidc object`

            Asserting party: a customer-registered OIDC federation issuer.

            - `type: optional "oidc"`

              default: oidc

            - `issuer: optional string or null`

              The federation issuer's URL. Null when the presented credential failed verification.

        - `ip_address: optional string or null`

        - `subject: optional string or null`

          The provider's verified identifier for the caller; its form depends on the provider.

        - `user_agent: optional string or null`

      - `AttestedDeviceActor object`

        An attested mobile device authenticated via Apple App Attest.

        - `type: optional "attested_device_actor"`

          default: attested_device_actor

        - `external_client_id: string`

        - `kid_hash: string`

        - `ip_address: optional string or null`

        - `user_agent: optional string or null`

    - `user_id: string`

    - `id: optional string`

      Unique identifier for the activity e.g. 'activity_abcd1234'

    - `created_at: optional string`

      When this activity occurred.

      format: date-time

    - `organization_id: optional string or null`

      Organization ID this activity is associated with

    - `organization_uuid: optional string or null`

      Organization UUID where the activity occurred. Null when the activity is not tied to an organization (for example, login and logout events or calls to the Compliance API).

    - `retained_by_another_directory: optional boolean or null`

      `true` if this deletion did not remove any of the user's organization memberships because another SCIM directory still lists the user. `null` or absent if it removed a membership, the user did not have any to remove, or this was not determined.

    - `retained_by_idp_connection_ids: optional array of string`

      The identity provider connections (e.g. "idpc_01Ab...") whose SCIM directories still list the user. Empty or absent unless `retained_by_another_directory` is `true`.

  - `ScimUserUpdated object`

    A SCIM user was updated.

    - `type: optional "scim_user_updated"`

      default: scim_user_updated

    - `actor: APIActor or UserActor or UnauthenticatedUserActor or 9 more`

      - `APIActor object`

        - `type: optional "api_actor"`

          default: api_actor

        - `api_key_id: string`

        - `ip_address: string`

        - `user_agent: string`

      - `UserActor object`

        - `type: optional "user_actor"`

          default: user_actor

        - `email_address: string`

          format: email

        - `ip_address: string`

        - `user_agent: string`

        - `user_id: string`

      - `UnauthenticatedUserActor object`

        - `type: optional "unauthenticated_user_actor"`

          default: unauthenticated_user_actor

        - `ip_address: string`

        - `user_agent: string`

        - `unauthenticated_email_address: optional string or null`

          format: email

      - `AnthropicActor object`

        - `type: optional "anthropic_actor"`

          default: anthropic_actor

        - `email_address: optional string or null`

          format: email

      - `SystemActor object`

        Automated background processing performed by Anthropic systems, acting
        without a user or customer credential.

        - `type: optional "system_actor"`

          default: system_actor

        - `service: optional string or null`

          Name of the automated process that performed the action, when known.

      - `AgentActor object`

        An agent acting under its own identity rather than a user's.

        - `type: optional "agent_actor"`

          default: agent_actor

        - `agent_id: string`

          The agent's ID, such as "cagt_01HX...".

      - `AdminAPIKeyActor object`

        - `type: optional "admin_api_key_actor"`

          default: admin_api_key_actor

        - `admin_api_key_id: string`

        - `ip_address: string`

        - `user_agent: string`

      - `ServiceAccountActor object`

        - `type: optional "service_account_actor"`

          default: service_account_actor

        - `ip_address: string`

        - `service_account_id: string`

        - `user_agent: string`

      - `ScimDirectorySyncActor object`

        - `type: optional "scim_directory_sync_actor"`

          default: scim_directory_sync_actor

        - `directory_id: string`

        - `workos_event_id: string`

        - `idp_connection_type: optional string or null`

      - `FederatedIdentityActor object`

        A federated external workload authenticated via a verified OIDC token.

        Carries the verified issuer, subject, and audience claims from the
        presented JWT.

        - `type: optional "federated_identity_actor"`

          default: federated_identity_actor

        - `issuer: string`

        - `subject: string`

        - `audience: optional array of string`

        - `ip_address: optional string or null`

        - `user_agent: optional string or null`

      - `FederatedActor object`

        An external identity asserted by a trusted provider — a cloud-provider
        gateway or a customer-registered federation issuer — acting without an
        Anthropic-provisioned account or service account.

        - `type: optional "federated_actor"`

          default: federated_actor

        - `provider: Aws or Azure or Gcp or Oidc`

          - `Aws object`

            Asserting party: the AWS account the organization is bound to.

            - `type: optional "aws"`

              default: aws

            - `account_id: string`

            - `signed_principal: string`

              The AWS-signed ARN of the IAM principal that requested the token.

          - `Azure object`

            Asserting party: the Azure subscription the organization is bound to.

            - `type: optional "azure"`

              default: azure

            - `subscription_id: string`

          - `Gcp object`

            Asserting party: the GCP project the organization is bound to.

            - `type: optional "gcp"`

              default: gcp

            - `project_number: string`

          - `Oidc object`

            Asserting party: a customer-registered OIDC federation issuer.

            - `type: optional "oidc"`

              default: oidc

            - `issuer: optional string or null`

              The federation issuer's URL. Null when the presented credential failed verification.

        - `ip_address: optional string or null`

        - `subject: optional string or null`

          The provider's verified identifier for the caller; its form depends on the provider.

        - `user_agent: optional string or null`

      - `AttestedDeviceActor object`

        An attested mobile device authenticated via Apple App Attest.

        - `type: optional "attested_device_actor"`

          default: attested_device_actor

        - `external_client_id: string`

        - `kid_hash: string`

        - `ip_address: optional string or null`

        - `user_agent: optional string or null`

    - `user_id: string`

    - `id: optional string`

      Unique identifier for the activity e.g. 'activity_abcd1234'

    - `created_at: optional string`

      When this activity occurred.

      format: date-time

    - `organization_id: optional string or null`

      Organization ID this activity is associated with

    - `organization_uuid: optional string or null`

      Organization UUID where the activity occurred. Null when the activity is not tied to an organization (for example, login and logout events or calls to the Compliance API).

  - `ScopedAPIKeyDeleted object`

    A scoped API key was deleted.

    - `type: optional "scoped_api_key_deleted"`

      default: scoped_api_key_deleted

    - `actor: APIActor or UserActor or UnauthenticatedUserActor or 9 more`

      - `APIActor object`

        - `type: optional "api_actor"`

          default: api_actor

        - `api_key_id: string`

        - `ip_address: string`

        - `user_agent: string`

      - `UserActor object`

        - `type: optional "user_actor"`

          default: user_actor

        - `email_address: string`

          format: email

        - `ip_address: string`

        - `user_agent: string`

        - `user_id: string`

      - `UnauthenticatedUserActor object`

        - `type: optional "unauthenticated_user_actor"`

          default: unauthenticated_user_actor

        - `ip_address: string`

        - `user_agent: string`

        - `unauthenticated_email_address: optional string or null`

          format: email

      - `AnthropicActor object`

        - `type: optional "anthropic_actor"`

          default: anthropic_actor

        - `email_address: optional string or null`

          format: email

      - `SystemActor object`

        Automated background processing performed by Anthropic systems, acting
        without a user or customer credential.

        - `type: optional "system_actor"`

          default: system_actor

        - `service: optional string or null`

          Name of the automated process that performed the action, when known.

      - `AgentActor object`

        An agent acting under its own identity rather than a user's.

        - `type: optional "agent_actor"`

          default: agent_actor

        - `agent_id: string`

          The agent's ID, such as "cagt_01HX...".

      - `AdminAPIKeyActor object`

        - `type: optional "admin_api_key_actor"`

          default: admin_api_key_actor

        - `admin_api_key_id: string`

        - `ip_address: string`

        - `user_agent: string`

      - `ServiceAccountActor object`

        - `type: optional "service_account_actor"`

          default: service_account_actor

        - `ip_address: string`

        - `service_account_id: string`

        - `user_agent: string`

      - `ScimDirectorySyncActor object`

        - `type: optional "scim_directory_sync_actor"`

          default: scim_directory_sync_actor

        - `directory_id: string`

        - `workos_event_id: string`

        - `idp_connection_type: optional string or null`

      - `FederatedIdentityActor object`

        A federated external workload authenticated via a verified OIDC token.

        Carries the verified issuer, subject, and audience claims from the
        presented JWT.

        - `type: optional "federated_identity_actor"`

          default: federated_identity_actor

        - `issuer: string`

        - `subject: string`

        - `audience: optional array of string`

        - `ip_address: optional string or null`

        - `user_agent: optional string or null`

      - `FederatedActor object`

        An external identity asserted by a trusted provider — a cloud-provider
        gateway or a customer-registered federation issuer — acting without an
        Anthropic-provisioned account or service account.

        - `type: optional "federated_actor"`

          default: federated_actor

        - `provider: Aws or Azure or Gcp or Oidc`

          - `Aws object`

            Asserting party: the AWS account the organization is bound to.

            - `type: optional "aws"`

              default: aws

            - `account_id: string`

            - `signed_principal: string`

              The AWS-signed ARN of the IAM principal that requested the token.

          - `Azure object`

            Asserting party: the Azure subscription the organization is bound to.

            - `type: optional "azure"`

              default: azure

            - `subscription_id: string`

          - `Gcp object`

            Asserting party: the GCP project the organization is bound to.

            - `type: optional "gcp"`

              default: gcp

            - `project_number: string`

          - `Oidc object`

            Asserting party: a customer-registered OIDC federation issuer.

            - `type: optional "oidc"`

              default: oidc

            - `issuer: optional string or null`

              The federation issuer's URL. Null when the presented credential failed verification.

        - `ip_address: optional string or null`

        - `subject: optional string or null`

          The provider's verified identifier for the caller; its form depends on the provider.

        - `user_agent: optional string or null`

      - `AttestedDeviceActor object`

        An attested mobile device authenticated via Apple App Attest.

        - `type: optional "attested_device_actor"`

          default: attested_device_actor

        - `external_client_id: string`

        - `kid_hash: string`

        - `ip_address: optional string or null`

        - `user_agent: optional string or null`

    - `api_key_id: string`

      Tagged ID of the deleted scoped API key

    - `api_key_name: string`

      Name of the deleted scoped API key

    - `id: optional string`

      Unique identifier for the activity e.g. 'activity_abcd1234'

    - `created_at: optional string`

      When this activity occurred.

      format: date-time

    - `organization_id: optional string or null`

      Organization ID this activity is associated with

    - `organization_uuid: optional string or null`

      Organization UUID where the activity occurred. Null when the activity is not tied to an organization (for example, login and logout events or calls to the Compliance API).

    - `scopes: optional array of string`

      Scopes the deleted key had

  - `ScopedAPIKeyUpdated object`

    A scoped API key was renamed or its activation state changed.

    - `type: optional "scoped_api_key_updated"`

      default: scoped_api_key_updated

    - `actor: APIActor or UserActor or UnauthenticatedUserActor or 9 more`

      - `APIActor object`

        - `type: optional "api_actor"`

          default: api_actor

        - `api_key_id: string`

        - `ip_address: string`

        - `user_agent: string`

      - `UserActor object`

        - `type: optional "user_actor"`

          default: user_actor

        - `email_address: string`

          format: email

        - `ip_address: string`

        - `user_agent: string`

        - `user_id: string`

      - `UnauthenticatedUserActor object`

        - `type: optional "unauthenticated_user_actor"`

          default: unauthenticated_user_actor

        - `ip_address: string`

        - `user_agent: string`

        - `unauthenticated_email_address: optional string or null`

          format: email

      - `AnthropicActor object`

        - `type: optional "anthropic_actor"`

          default: anthropic_actor

        - `email_address: optional string or null`

          format: email

      - `SystemActor object`

        Automated background processing performed by Anthropic systems, acting
        without a user or customer credential.

        - `type: optional "system_actor"`

          default: system_actor

        - `service: optional string or null`

          Name of the automated process that performed the action, when known.

      - `AgentActor object`

        An agent acting under its own identity rather than a user's.

        - `type: optional "agent_actor"`

          default: agent_actor

        - `agent_id: string`

          The agent's ID, such as "cagt_01HX...".

      - `AdminAPIKeyActor object`

        - `type: optional "admin_api_key_actor"`

          default: admin_api_key_actor

        - `admin_api_key_id: string`

        - `ip_address: string`

        - `user_agent: string`

      - `ServiceAccountActor object`

        - `type: optional "service_account_actor"`

          default: service_account_actor

        - `ip_address: string`

        - `service_account_id: string`

        - `user_agent: string`

      - `ScimDirectorySyncActor object`

        - `type: optional "scim_directory_sync_actor"`

          default: scim_directory_sync_actor

        - `directory_id: string`

        - `workos_event_id: string`

        - `idp_connection_type: optional string or null`

      - `FederatedIdentityActor object`

        A federated external workload authenticated via a verified OIDC token.

        Carries the verified issuer, subject, and audience claims from the
        presented JWT.

        - `type: optional "federated_identity_actor"`

          default: federated_identity_actor

        - `issuer: string`

        - `subject: string`

        - `audience: optional array of string`

        - `ip_address: optional string or null`

        - `user_agent: optional string or null`

      - `FederatedActor object`

        An external identity asserted by a trusted provider — a cloud-provider
        gateway or a customer-registered federation issuer — acting without an
        Anthropic-provisioned account or service account.

        - `type: optional "federated_actor"`

          default: federated_actor

        - `provider: Aws or Azure or Gcp or Oidc`

          - `Aws object`

            Asserting party: the AWS account the organization is bound to.

            - `type: optional "aws"`

              default: aws

            - `account_id: string`

            - `signed_principal: string`

              The AWS-signed ARN of the IAM principal that requested the token.

          - `Azure object`

            Asserting party: the Azure subscription the organization is bound to.

            - `type: optional "azure"`

              default: azure

            - `subscription_id: string`

          - `Gcp object`

            Asserting party: the GCP project the organization is bound to.

            - `type: optional "gcp"`

              default: gcp

            - `project_number: string`

          - `Oidc object`

            Asserting party: a customer-registered OIDC federation issuer.

            - `type: optional "oidc"`

              default: oidc

            - `issuer: optional string or null`

              The federation issuer's URL. Null when the presented credential failed verification.

        - `ip_address: optional string or null`

        - `subject: optional string or null`

          The provider's verified identifier for the caller; its form depends on the provider.

        - `user_agent: optional string or null`

      - `AttestedDeviceActor object`

        An attested mobile device authenticated via Apple App Attest.

        - `type: optional "attested_device_actor"`

          default: attested_device_actor

        - `external_client_id: string`

        - `kid_hash: string`

        - `ip_address: optional string or null`

        - `user_agent: optional string or null`

    - `api_key_id: string`

      Tagged ID of the updated scoped API key

    - `id: optional string`

      Unique identifier for the activity e.g. 'activity_abcd1234'

    - `created_at: optional string`

      When this activity occurred.

      format: date-time

    - `organization_id: optional string or null`

      Organization ID this activity is associated with

    - `organization_uuid: optional string or null`

      Organization UUID where the activity occurred. Null when the activity is not tied to an organization (for example, login and logout events or calls to the Compliance API).

    - `updates: optional array of object`

      The field-level changes applied in this update

      - `type: "activation_state" or "name" or "unspecified"`

        The scoped API key field that changed

        - `"activation_state"`

        - `"name"`

        - `"unspecified"`

      - `current_value: string`

        Field value immediately after this change

      - `previous_value: string`

        Field value immediately before this change

  - `SeatTierChangesCancelled object`

    Scheduled seat tier downgrades were cancelled.

    - `type: optional "seat_tier_changes_cancelled"`

      default: seat_tier_changes_cancelled

    - `actor: APIActor or UserActor or UnauthenticatedUserActor or 9 more`

      - `APIActor object`

        - `type: optional "api_actor"`

          default: api_actor

        - `api_key_id: string`

        - `ip_address: string`

        - `user_agent: string`

      - `UserActor object`

        - `type: optional "user_actor"`

          default: user_actor

        - `email_address: string`

          format: email

        - `ip_address: string`

        - `user_agent: string`

        - `user_id: string`

      - `UnauthenticatedUserActor object`

        - `type: optional "unauthenticated_user_actor"`

          default: unauthenticated_user_actor

        - `ip_address: string`

        - `user_agent: string`

        - `unauthenticated_email_address: optional string or null`

          format: email

      - `AnthropicActor object`

        - `type: optional "anthropic_actor"`

          default: anthropic_actor

        - `email_address: optional string or null`

          format: email

      - `SystemActor object`

        Automated background processing performed by Anthropic systems, acting
        without a user or customer credential.

        - `type: optional "system_actor"`

          default: system_actor

        - `service: optional string or null`

          Name of the automated process that performed the action, when known.

      - `AgentActor object`

        An agent acting under its own identity rather than a user's.

        - `type: optional "agent_actor"`

          default: agent_actor

        - `agent_id: string`

          The agent's ID, such as "cagt_01HX...".

      - `AdminAPIKeyActor object`

        - `type: optional "admin_api_key_actor"`

          default: admin_api_key_actor

        - `admin_api_key_id: string`

        - `ip_address: string`

        - `user_agent: string`

      - `ServiceAccountActor object`

        - `type: optional "service_account_actor"`

          default: service_account_actor

        - `ip_address: string`

        - `service_account_id: string`

        - `user_agent: string`

      - `ScimDirectorySyncActor object`

        - `type: optional "scim_directory_sync_actor"`

          default: scim_directory_sync_actor

        - `directory_id: string`

        - `workos_event_id: string`

        - `idp_connection_type: optional string or null`

      - `FederatedIdentityActor object`

        A federated external workload authenticated via a verified OIDC token.

        Carries the verified issuer, subject, and audience claims from the
        presented JWT.

        - `type: optional "federated_identity_actor"`

          default: federated_identity_actor

        - `issuer: string`

        - `subject: string`

        - `audience: optional array of string`

        - `ip_address: optional string or null`

        - `user_agent: optional string or null`

      - `FederatedActor object`

        An external identity asserted by a trusted provider — a cloud-provider
        gateway or a customer-registered federation issuer — acting without an
        Anthropic-provisioned account or service account.

        - `type: optional "federated_actor"`

          default: federated_actor

        - `provider: Aws or Azure or Gcp or Oidc`

          - `Aws object`

            Asserting party: the AWS account the organization is bound to.

            - `type: optional "aws"`

              default: aws

            - `account_id: string`

            - `signed_principal: string`

              The AWS-signed ARN of the IAM principal that requested the token.

          - `Azure object`

            Asserting party: the Azure subscription the organization is bound to.

            - `type: optional "azure"`

              default: azure

            - `subscription_id: string`

          - `Gcp object`

            Asserting party: the GCP project the organization is bound to.

            - `type: optional "gcp"`

              default: gcp

            - `project_number: string`

          - `Oidc object`

            Asserting party: a customer-registered OIDC federation issuer.

            - `type: optional "oidc"`

              default: oidc

            - `issuer: optional string or null`

              The federation issuer's URL. Null when the presented credential failed verification.

        - `ip_address: optional string or null`

        - `subject: optional string or null`

          The provider's verified identifier for the caller; its form depends on the provider.

        - `user_agent: optional string or null`

      - `AttestedDeviceActor object`

        An attested mobile device authenticated via Apple App Attest.

        - `type: optional "attested_device_actor"`

          default: attested_device_actor

        - `external_client_id: string`

        - `kid_hash: string`

        - `ip_address: optional string or null`

        - `user_agent: optional string or null`

    - `id: optional string`

      Unique identifier for the activity e.g. 'activity_abcd1234'

    - `created_at: optional string`

      When this activity occurred.

      format: date-time

    - `organization_id: optional string or null`

      Organization ID this activity is associated with

    - `organization_uuid: optional string or null`

      Organization UUID where the activity occurred. Null when the activity is not tied to an organization (for example, login and logout events or calls to the Compliance API).

  - `SeatTiersPurchased object`

    Seat tiers were purchased or upgraded on a subscription.

    - `type: optional "seat_tiers_purchased"`

      default: seat_tiers_purchased

    - `actor: APIActor or UserActor or UnauthenticatedUserActor or 9 more`

      - `APIActor object`

        - `type: optional "api_actor"`

          default: api_actor

        - `api_key_id: string`

        - `ip_address: string`

        - `user_agent: string`

      - `UserActor object`

        - `type: optional "user_actor"`

          default: user_actor

        - `email_address: string`

          format: email

        - `ip_address: string`

        - `user_agent: string`

        - `user_id: string`

      - `UnauthenticatedUserActor object`

        - `type: optional "unauthenticated_user_actor"`

          default: unauthenticated_user_actor

        - `ip_address: string`

        - `user_agent: string`

        - `unauthenticated_email_address: optional string or null`

          format: email

      - `AnthropicActor object`

        - `type: optional "anthropic_actor"`

          default: anthropic_actor

        - `email_address: optional string or null`

          format: email

      - `SystemActor object`

        Automated background processing performed by Anthropic systems, acting
        without a user or customer credential.

        - `type: optional "system_actor"`

          default: system_actor

        - `service: optional string or null`

          Name of the automated process that performed the action, when known.

      - `AgentActor object`

        An agent acting under its own identity rather than a user's.

        - `type: optional "agent_actor"`

          default: agent_actor

        - `agent_id: string`

          The agent's ID, such as "cagt_01HX...".

      - `AdminAPIKeyActor object`

        - `type: optional "admin_api_key_actor"`

          default: admin_api_key_actor

        - `admin_api_key_id: string`

        - `ip_address: string`

        - `user_agent: string`

      - `ServiceAccountActor object`

        - `type: optional "service_account_actor"`

          default: service_account_actor

        - `ip_address: string`

        - `service_account_id: string`

        - `user_agent: string`

      - `ScimDirectorySyncActor object`

        - `type: optional "scim_directory_sync_actor"`

          default: scim_directory_sync_actor

        - `directory_id: string`

        - `workos_event_id: string`

        - `idp_connection_type: optional string or null`

      - `FederatedIdentityActor object`

        A federated external workload authenticated via a verified OIDC token.

        Carries the verified issuer, subject, and audience claims from the
        presented JWT.

        - `type: optional "federated_identity_actor"`

          default: federated_identity_actor

        - `issuer: string`

        - `subject: string`

        - `audience: optional array of string`

        - `ip_address: optional string or null`

        - `user_agent: optional string or null`

      - `FederatedActor object`

        An external identity asserted by a trusted provider — a cloud-provider
        gateway or a customer-registered federation issuer — acting without an
        Anthropic-provisioned account or service account.

        - `type: optional "federated_actor"`

          default: federated_actor

        - `provider: Aws or Azure or Gcp or Oidc`

          - `Aws object`

            Asserting party: the AWS account the organization is bound to.

            - `type: optional "aws"`

              default: aws

            - `account_id: string`

            - `signed_principal: string`

              The AWS-signed ARN of the IAM principal that requested the token.

          - `Azure object`

            Asserting party: the Azure subscription the organization is bound to.

            - `type: optional "azure"`

              default: azure

            - `subscription_id: string`

          - `Gcp object`

            Asserting party: the GCP project the organization is bound to.

            - `type: optional "gcp"`

              default: gcp

            - `project_number: string`

          - `Oidc object`

            Asserting party: a customer-registered OIDC federation issuer.

            - `type: optional "oidc"`

              default: oidc

            - `issuer: optional string or null`

              The federation issuer's URL. Null when the presented credential failed verification.

        - `ip_address: optional string or null`

        - `subject: optional string or null`

          The provider's verified identifier for the caller; its form depends on the provider.

        - `user_agent: optional string or null`

      - `AttestedDeviceActor object`

        An attested mobile device authenticated via Apple App Attest.

        - `type: optional "attested_device_actor"`

          default: attested_device_actor

        - `external_client_id: string`

        - `kid_hash: string`

        - `ip_address: optional string or null`

        - `user_agent: optional string or null`

    - `id: optional string`

      Unique identifier for the activity e.g. 'activity_abcd1234'

    - `created_at: optional string`

      When this activity occurred.

      format: date-time

    - `item_allocations: optional map[number] or null`

      Desired seat tier allocations (item type to quantity).

    - `organization_id: optional string or null`

      Organization ID this activity is associated with

    - `organization_uuid: optional string or null`

      Organization UUID where the activity occurred. Null when the activity is not tied to an organization (for example, login and logout events or calls to the Compliance API).

  - `ServiceCreated object`

    Activity logged when an org service is explicitly created.

    - `type: optional "service_created"`

      default: service_created

    - `actor: APIActor or UserActor or UnauthenticatedUserActor or 9 more`

      - `APIActor object`

        - `type: optional "api_actor"`

          default: api_actor

        - `api_key_id: string`

        - `ip_address: string`

        - `user_agent: string`

      - `UserActor object`

        - `type: optional "user_actor"`

          default: user_actor

        - `email_address: string`

          format: email

        - `ip_address: string`

        - `user_agent: string`

        - `user_id: string`

      - `UnauthenticatedUserActor object`

        - `type: optional "unauthenticated_user_actor"`

          default: unauthenticated_user_actor

        - `ip_address: string`

        - `user_agent: string`

        - `unauthenticated_email_address: optional string or null`

          format: email

      - `AnthropicActor object`

        - `type: optional "anthropic_actor"`

          default: anthropic_actor

        - `email_address: optional string or null`

          format: email

      - `SystemActor object`

        Automated background processing performed by Anthropic systems, acting
        without a user or customer credential.

        - `type: optional "system_actor"`

          default: system_actor

        - `service: optional string or null`

          Name of the automated process that performed the action, when known.

      - `AgentActor object`

        An agent acting under its own identity rather than a user's.

        - `type: optional "agent_actor"`

          default: agent_actor

        - `agent_id: string`

          The agent's ID, such as "cagt_01HX...".

      - `AdminAPIKeyActor object`

        - `type: optional "admin_api_key_actor"`

          default: admin_api_key_actor

        - `admin_api_key_id: string`

        - `ip_address: string`

        - `user_agent: string`

      - `ServiceAccountActor object`

        - `type: optional "service_account_actor"`

          default: service_account_actor

        - `ip_address: string`

        - `service_account_id: string`

        - `user_agent: string`

      - `ScimDirectorySyncActor object`

        - `type: optional "scim_directory_sync_actor"`

          default: scim_directory_sync_actor

        - `directory_id: string`

        - `workos_event_id: string`

        - `idp_connection_type: optional string or null`

      - `FederatedIdentityActor object`

        A federated external workload authenticated via a verified OIDC token.

        Carries the verified issuer, subject, and audience claims from the
        presented JWT.

        - `type: optional "federated_identity_actor"`

          default: federated_identity_actor

        - `issuer: string`

        - `subject: string`

        - `audience: optional array of string`

        - `ip_address: optional string or null`

        - `user_agent: optional string or null`

      - `FederatedActor object`

        An external identity asserted by a trusted provider — a cloud-provider
        gateway or a customer-registered federation issuer — acting without an
        Anthropic-provisioned account or service account.

        - `type: optional "federated_actor"`

          default: federated_actor

        - `provider: Aws or Azure or Gcp or Oidc`

          - `Aws object`

            Asserting party: the AWS account the organization is bound to.

            - `type: optional "aws"`

              default: aws

            - `account_id: string`

            - `signed_principal: string`

              The AWS-signed ARN of the IAM principal that requested the token.

          - `Azure object`

            Asserting party: the Azure subscription the organization is bound to.

            - `type: optional "azure"`

              default: azure

            - `subscription_id: string`

          - `Gcp object`

            Asserting party: the GCP project the organization is bound to.

            - `type: optional "gcp"`

              default: gcp

            - `project_number: string`

          - `Oidc object`

            Asserting party: a customer-registered OIDC federation issuer.

            - `type: optional "oidc"`

              default: oidc

            - `issuer: optional string or null`

              The federation issuer's URL. Null when the presented credential failed verification.

        - `ip_address: optional string or null`

        - `subject: optional string or null`

          The provider's verified identifier for the caller; its form depends on the provider.

        - `user_agent: optional string or null`

      - `AttestedDeviceActor object`

        An attested mobile device authenticated via Apple App Attest.

        - `type: optional "attested_device_actor"`

          default: attested_device_actor

        - `external_client_id: string`

        - `kid_hash: string`

        - `ip_address: optional string or null`

        - `user_agent: optional string or null`

    - `service_name: string`

      The org service name (e.g., 'external:my-service')

    - `id: optional string`

      Unique identifier for the activity e.g. 'activity_abcd1234'

    - `created_at: optional string`

      When this activity occurred.

      format: date-time

    - `organization_id: optional string or null`

      Organization ID this activity is associated with

    - `organization_uuid: optional string or null`

      Organization UUID where the activity occurred. Null when the activity is not tied to an organization (for example, login and logout events or calls to the Compliance API).

  - `ServiceDeleted object`

    Activity logged when an org service is deleted.

    - `type: optional "service_deleted"`

      default: service_deleted

    - `actor: APIActor or UserActor or UnauthenticatedUserActor or 9 more`

      - `APIActor object`

        - `type: optional "api_actor"`

          default: api_actor

        - `api_key_id: string`

        - `ip_address: string`

        - `user_agent: string`

      - `UserActor object`

        - `type: optional "user_actor"`

          default: user_actor

        - `email_address: string`

          format: email

        - `ip_address: string`

        - `user_agent: string`

        - `user_id: string`

      - `UnauthenticatedUserActor object`

        - `type: optional "unauthenticated_user_actor"`

          default: unauthenticated_user_actor

        - `ip_address: string`

        - `user_agent: string`

        - `unauthenticated_email_address: optional string or null`

          format: email

      - `AnthropicActor object`

        - `type: optional "anthropic_actor"`

          default: anthropic_actor

        - `email_address: optional string or null`

          format: email

      - `SystemActor object`

        Automated background processing performed by Anthropic systems, acting
        without a user or customer credential.

        - `type: optional "system_actor"`

          default: system_actor

        - `service: optional string or null`

          Name of the automated process that performed the action, when known.

      - `AgentActor object`

        An agent acting under its own identity rather than a user's.

        - `type: optional "agent_actor"`

          default: agent_actor

        - `agent_id: string`

          The agent's ID, such as "cagt_01HX...".

      - `AdminAPIKeyActor object`

        - `type: optional "admin_api_key_actor"`

          default: admin_api_key_actor

        - `admin_api_key_id: string`

        - `ip_address: string`

        - `user_agent: string`

      - `ServiceAccountActor object`

        - `type: optional "service_account_actor"`

          default: service_account_actor

        - `ip_address: string`

        - `service_account_id: string`

        - `user_agent: string`

      - `ScimDirectorySyncActor object`

        - `type: optional "scim_directory_sync_actor"`

          default: scim_directory_sync_actor

        - `directory_id: string`

        - `workos_event_id: string`

        - `idp_connection_type: optional string or null`

      - `FederatedIdentityActor object`

        A federated external workload authenticated via a verified OIDC token.

        Carries the verified issuer, subject, and audience claims from the
        presented JWT.

        - `type: optional "federated_identity_actor"`

          default: federated_identity_actor

        - `issuer: string`

        - `subject: string`

        - `audience: optional array of string`

        - `ip_address: optional string or null`

        - `user_agent: optional string or null`

      - `FederatedActor object`

        An external identity asserted by a trusted provider — a cloud-provider
        gateway or a customer-registered federation issuer — acting without an
        Anthropic-provisioned account or service account.

        - `type: optional "federated_actor"`

          default: federated_actor

        - `provider: Aws or Azure or Gcp or Oidc`

          - `Aws object`

            Asserting party: the AWS account the organization is bound to.

            - `type: optional "aws"`

              default: aws

            - `account_id: string`

            - `signed_principal: string`

              The AWS-signed ARN of the IAM principal that requested the token.

          - `Azure object`

            Asserting party: the Azure subscription the organization is bound to.

            - `type: optional "azure"`

              default: azure

            - `subscription_id: string`

          - `Gcp object`

            Asserting party: the GCP project the organization is bound to.

            - `type: optional "gcp"`

              default: gcp

            - `project_number: string`

          - `Oidc object`

            Asserting party: a customer-registered OIDC federation issuer.

            - `type: optional "oidc"`

              default: oidc

            - `issuer: optional string or null`

              The federation issuer's URL. Null when the presented credential failed verification.

        - `ip_address: optional string or null`

        - `subject: optional string or null`

          The provider's verified identifier for the caller; its form depends on the provider.

        - `user_agent: optional string or null`

      - `AttestedDeviceActor object`

        An attested mobile device authenticated via Apple App Attest.

        - `type: optional "attested_device_actor"`

          default: attested_device_actor

        - `external_client_id: string`

        - `kid_hash: string`

        - `ip_address: optional string or null`

        - `user_agent: optional string or null`

    - `service_name: string`

      The org service name (e.g., 'external:my-service')

    - `id: optional string`

      Unique identifier for the activity e.g. 'activity_abcd1234'

    - `created_at: optional string`

      When this activity occurred.

      format: date-time

    - `organization_id: optional string or null`

      Organization ID this activity is associated with

    - `organization_uuid: optional string or null`

      Organization UUID where the activity occurred. Null when the activity is not tied to an organization (for example, login and logout events or calls to the Compliance API).

  - `ServiceKeyCreated object`

    Activity logged when a new org service key is created.

    - `type: optional "service_key_created"`

      default: service_key_created

    - `actor: APIActor or UserActor or UnauthenticatedUserActor or 9 more`

      - `APIActor object`

        - `type: optional "api_actor"`

          default: api_actor

        - `api_key_id: string`

        - `ip_address: string`

        - `user_agent: string`

      - `UserActor object`

        - `type: optional "user_actor"`

          default: user_actor

        - `email_address: string`

          format: email

        - `ip_address: string`

        - `user_agent: string`

        - `user_id: string`

      - `UnauthenticatedUserActor object`

        - `type: optional "unauthenticated_user_actor"`

          default: unauthenticated_user_actor

        - `ip_address: string`

        - `user_agent: string`

        - `unauthenticated_email_address: optional string or null`

          format: email

      - `AnthropicActor object`

        - `type: optional "anthropic_actor"`

          default: anthropic_actor

        - `email_address: optional string or null`

          format: email

      - `SystemActor object`

        Automated background processing performed by Anthropic systems, acting
        without a user or customer credential.

        - `type: optional "system_actor"`

          default: system_actor

        - `service: optional string or null`

          Name of the automated process that performed the action, when known.

      - `AgentActor object`

        An agent acting under its own identity rather than a user's.

        - `type: optional "agent_actor"`

          default: agent_actor

        - `agent_id: string`

          The agent's ID, such as "cagt_01HX...".

      - `AdminAPIKeyActor object`

        - `type: optional "admin_api_key_actor"`

          default: admin_api_key_actor

        - `admin_api_key_id: string`

        - `ip_address: string`

        - `user_agent: string`

      - `ServiceAccountActor object`

        - `type: optional "service_account_actor"`

          default: service_account_actor

        - `ip_address: string`

        - `service_account_id: string`

        - `user_agent: string`

      - `ScimDirectorySyncActor object`

        - `type: optional "scim_directory_sync_actor"`

          default: scim_directory_sync_actor

        - `directory_id: string`

        - `workos_event_id: string`

        - `idp_connection_type: optional string or null`

      - `FederatedIdentityActor object`

        A federated external workload authenticated via a verified OIDC token.

        Carries the verified issuer, subject, and audience claims from the
        presented JWT.

        - `type: optional "federated_identity_actor"`

          default: federated_identity_actor

        - `issuer: string`

        - `subject: string`

        - `audience: optional array of string`

        - `ip_address: optional string or null`

        - `user_agent: optional string or null`

      - `FederatedActor object`

        An external identity asserted by a trusted provider — a cloud-provider
        gateway or a customer-registered federation issuer — acting without an
        Anthropic-provisioned account or service account.

        - `type: optional "federated_actor"`

          default: federated_actor

        - `provider: Aws or Azure or Gcp or Oidc`

          - `Aws object`

            Asserting party: the AWS account the organization is bound to.

            - `type: optional "aws"`

              default: aws

            - `account_id: string`

            - `signed_principal: string`

              The AWS-signed ARN of the IAM principal that requested the token.

          - `Azure object`

            Asserting party: the Azure subscription the organization is bound to.

            - `type: optional "azure"`

              default: azure

            - `subscription_id: string`

          - `Gcp object`

            Asserting party: the GCP project the organization is bound to.

            - `type: optional "gcp"`

              default: gcp

            - `project_number: string`

          - `Oidc object`

            Asserting party: a customer-registered OIDC federation issuer.

            - `type: optional "oidc"`

              default: oidc

            - `issuer: optional string or null`

              The federation issuer's URL. Null when the presented credential failed verification.

        - `ip_address: optional string or null`

        - `subject: optional string or null`

          The provider's verified identifier for the caller; its form depends on the provider.

        - `user_agent: optional string or null`

      - `AttestedDeviceActor object`

        An attested mobile device authenticated via Apple App Attest.

        - `type: optional "attested_device_actor"`

          default: attested_device_actor

        - `external_client_id: string`

        - `kid_hash: string`

        - `ip_address: optional string or null`

        - `user_agent: optional string or null`

    - `is_service_created: boolean`

      Whether the org service was implicitly created in this request

    - `key_name: string`

      The human-readable name of the key

    - `service_name: string`

      The service name this key belongs to

    - `id: optional string`

      Unique identifier for the activity e.g. 'activity_abcd1234'

    - `created_at: optional string`

      When this activity occurred.

      format: date-time

    - `organization_id: optional string or null`

      Organization ID this activity is associated with

    - `organization_uuid: optional string or null`

      Organization UUID where the activity occurred. Null when the activity is not tied to an organization (for example, login and logout events or calls to the Compliance API).

    - `scopes: optional array of string`

      The scopes granted to this service key

    - `service_key_id: optional string or null`

      The ID of the created service key

  - `ServiceKeyRevoked object`

    Activity logged when an org service key is revoked.

    - `type: optional "service_key_revoked"`

      default: service_key_revoked

    - `actor: APIActor or UserActor or UnauthenticatedUserActor or 9 more`

      - `APIActor object`

        - `type: optional "api_actor"`

          default: api_actor

        - `api_key_id: string`

        - `ip_address: string`

        - `user_agent: string`

      - `UserActor object`

        - `type: optional "user_actor"`

          default: user_actor

        - `email_address: string`

          format: email

        - `ip_address: string`

        - `user_agent: string`

        - `user_id: string`

      - `UnauthenticatedUserActor object`

        - `type: optional "unauthenticated_user_actor"`

          default: unauthenticated_user_actor

        - `ip_address: string`

        - `user_agent: string`

        - `unauthenticated_email_address: optional string or null`

          format: email

      - `AnthropicActor object`

        - `type: optional "anthropic_actor"`

          default: anthropic_actor

        - `email_address: optional string or null`

          format: email

      - `SystemActor object`

        Automated background processing performed by Anthropic systems, acting
        without a user or customer credential.

        - `type: optional "system_actor"`

          default: system_actor

        - `service: optional string or null`

          Name of the automated process that performed the action, when known.

      - `AgentActor object`

        An agent acting under its own identity rather than a user's.

        - `type: optional "agent_actor"`

          default: agent_actor

        - `agent_id: string`

          The agent's ID, such as "cagt_01HX...".

      - `AdminAPIKeyActor object`

        - `type: optional "admin_api_key_actor"`

          default: admin_api_key_actor

        - `admin_api_key_id: string`

        - `ip_address: string`

        - `user_agent: string`

      - `ServiceAccountActor object`

        - `type: optional "service_account_actor"`

          default: service_account_actor

        - `ip_address: string`

        - `service_account_id: string`

        - `user_agent: string`

      - `ScimDirectorySyncActor object`

        - `type: optional "scim_directory_sync_actor"`

          default: scim_directory_sync_actor

        - `directory_id: string`

        - `workos_event_id: string`

        - `idp_connection_type: optional string or null`

      - `FederatedIdentityActor object`

        A federated external workload authenticated via a verified OIDC token.

        Carries the verified issuer, subject, and audience claims from the
        presented JWT.

        - `type: optional "federated_identity_actor"`

          default: federated_identity_actor

        - `issuer: string`

        - `subject: string`

        - `audience: optional array of string`

        - `ip_address: optional string or null`

        - `user_agent: optional string or null`

      - `FederatedActor object`

        An external identity asserted by a trusted provider — a cloud-provider
        gateway or a customer-registered federation issuer — acting without an
        Anthropic-provisioned account or service account.

        - `type: optional "federated_actor"`

          default: federated_actor

        - `provider: Aws or Azure or Gcp or Oidc`

          - `Aws object`

            Asserting party: the AWS account the organization is bound to.

            - `type: optional "aws"`

              default: aws

            - `account_id: string`

            - `signed_principal: string`

              The AWS-signed ARN of the IAM principal that requested the token.

          - `Azure object`

            Asserting party: the Azure subscription the organization is bound to.

            - `type: optional "azure"`

              default: azure

            - `subscription_id: string`

          - `Gcp object`

            Asserting party: the GCP project the organization is bound to.

            - `type: optional "gcp"`

              default: gcp

            - `project_number: string`

          - `Oidc object`

            Asserting party: a customer-registered OIDC federation issuer.

            - `type: optional "oidc"`

              default: oidc

            - `issuer: optional string or null`

              The federation issuer's URL. Null when the presented credential failed verification.

        - `ip_address: optional string or null`

        - `subject: optional string or null`

          The provider's verified identifier for the caller; its form depends on the provider.

        - `user_agent: optional string or null`

      - `AttestedDeviceActor object`

        An attested mobile device authenticated via Apple App Attest.

        - `type: optional "attested_device_actor"`

          default: attested_device_actor

        - `external_client_id: string`

        - `kid_hash: string`

        - `ip_address: optional string or null`

        - `user_agent: optional string or null`

    - `service_key_id: string`

      The tagged ID of the revoked service key

    - `service_name: string`

      The service name this key belongs to

    - `id: optional string`

      Unique identifier for the activity e.g. 'activity_abcd1234'

    - `created_at: optional string`

      When this activity occurred.

      format: date-time

    - `organization_id: optional string or null`

      Organization ID this activity is associated with

    - `organization_uuid: optional string or null`

      Organization UUID where the activity occurred. Null when the activity is not tied to an organization (for example, login and logout events or calls to the Compliance API).

  - `SessionRevoked object`

    User revoked a specific session.

    - `type: optional "session_revoked"`

      default: session_revoked

    - `actor: APIActor or UserActor or UnauthenticatedUserActor or 9 more`

      - `APIActor object`

        - `type: optional "api_actor"`

          default: api_actor

        - `api_key_id: string`

        - `ip_address: string`

        - `user_agent: string`

      - `UserActor object`

        - `type: optional "user_actor"`

          default: user_actor

        - `email_address: string`

          format: email

        - `ip_address: string`

        - `user_agent: string`

        - `user_id: string`

      - `UnauthenticatedUserActor object`

        - `type: optional "unauthenticated_user_actor"`

          default: unauthenticated_user_actor

        - `ip_address: string`

        - `user_agent: string`

        - `unauthenticated_email_address: optional string or null`

          format: email

      - `AnthropicActor object`

        - `type: optional "anthropic_actor"`

          default: anthropic_actor

        - `email_address: optional string or null`

          format: email

      - `SystemActor object`

        Automated background processing performed by Anthropic systems, acting
        without a user or customer credential.

        - `type: optional "system_actor"`

          default: system_actor

        - `service: optional string or null`

          Name of the automated process that performed the action, when known.

      - `AgentActor object`

        An agent acting under its own identity rather than a user's.

        - `type: optional "agent_actor"`

          default: agent_actor

        - `agent_id: string`

          The agent's ID, such as "cagt_01HX...".

      - `AdminAPIKeyActor object`

        - `type: optional "admin_api_key_actor"`

          default: admin_api_key_actor

        - `admin_api_key_id: string`

        - `ip_address: string`

        - `user_agent: string`

      - `ServiceAccountActor object`

        - `type: optional "service_account_actor"`

          default: service_account_actor

        - `ip_address: string`

        - `service_account_id: string`

        - `user_agent: string`

      - `ScimDirectorySyncActor object`

        - `type: optional "scim_directory_sync_actor"`

          default: scim_directory_sync_actor

        - `directory_id: string`

        - `workos_event_id: string`

        - `idp_connection_type: optional string or null`

      - `FederatedIdentityActor object`

        A federated external workload authenticated via a verified OIDC token.

        Carries the verified issuer, subject, and audience claims from the
        presented JWT.

        - `type: optional "federated_identity_actor"`

          default: federated_identity_actor

        - `issuer: string`

        - `subject: string`

        - `audience: optional array of string`

        - `ip_address: optional string or null`

        - `user_agent: optional string or null`

      - `FederatedActor object`

        An external identity asserted by a trusted provider — a cloud-provider
        gateway or a customer-registered federation issuer — acting without an
        Anthropic-provisioned account or service account.

        - `type: optional "federated_actor"`

          default: federated_actor

        - `provider: Aws or Azure or Gcp or Oidc`

          - `Aws object`

            Asserting party: the AWS account the organization is bound to.

            - `type: optional "aws"`

              default: aws

            - `account_id: string`

            - `signed_principal: string`

              The AWS-signed ARN of the IAM principal that requested the token.

          - `Azure object`

            Asserting party: the Azure subscription the organization is bound to.

            - `type: optional "azure"`

              default: azure

            - `subscription_id: string`

          - `Gcp object`

            Asserting party: the GCP project the organization is bound to.

            - `type: optional "gcp"`

              default: gcp

            - `project_number: string`

          - `Oidc object`

            Asserting party: a customer-registered OIDC federation issuer.

            - `type: optional "oidc"`

              default: oidc

            - `issuer: optional string or null`

              The federation issuer's URL. Null when the presented credential failed verification.

        - `ip_address: optional string or null`

        - `subject: optional string or null`

          The provider's verified identifier for the caller; its form depends on the provider.

        - `user_agent: optional string or null`

      - `AttestedDeviceActor object`

        An attested mobile device authenticated via Apple App Attest.

        - `type: optional "attested_device_actor"`

          default: attested_device_actor

        - `external_client_id: string`

        - `kid_hash: string`

        - `ip_address: optional string or null`

        - `user_agent: optional string or null`

    - `id: optional string`

      Unique identifier for the activity e.g. 'activity_abcd1234'

    - `created_at: optional string`

      When this activity occurred.

      format: date-time

    - `organization_id: optional string or null`

      Organization ID this activity is associated with

    - `organization_uuid: optional string or null`

      Organization UUID where the activity occurred. Null when the activity is not tied to an organization (for example, login and logout events or calls to the Compliance API).

  - `SessionShareAccessed object`

    Session share was accessed.

    - `type: optional "session_share_accessed"`

      default: session_share_accessed

    - `actor: APIActor or UserActor or UnauthenticatedUserActor or 9 more`

      - `APIActor object`

        - `type: optional "api_actor"`

          default: api_actor

        - `api_key_id: string`

        - `ip_address: string`

        - `user_agent: string`

      - `UserActor object`

        - `type: optional "user_actor"`

          default: user_actor

        - `email_address: string`

          format: email

        - `ip_address: string`

        - `user_agent: string`

        - `user_id: string`

      - `UnauthenticatedUserActor object`

        - `type: optional "unauthenticated_user_actor"`

          default: unauthenticated_user_actor

        - `ip_address: string`

        - `user_agent: string`

        - `unauthenticated_email_address: optional string or null`

          format: email

      - `AnthropicActor object`

        - `type: optional "anthropic_actor"`

          default: anthropic_actor

        - `email_address: optional string or null`

          format: email

      - `SystemActor object`

        Automated background processing performed by Anthropic systems, acting
        without a user or customer credential.

        - `type: optional "system_actor"`

          default: system_actor

        - `service: optional string or null`

          Name of the automated process that performed the action, when known.

      - `AgentActor object`

        An agent acting under its own identity rather than a user's.

        - `type: optional "agent_actor"`

          default: agent_actor

        - `agent_id: string`

          The agent's ID, such as "cagt_01HX...".

      - `AdminAPIKeyActor object`

        - `type: optional "admin_api_key_actor"`

          default: admin_api_key_actor

        - `admin_api_key_id: string`

        - `ip_address: string`

        - `user_agent: string`

      - `ServiceAccountActor object`

        - `type: optional "service_account_actor"`

          default: service_account_actor

        - `ip_address: string`

        - `service_account_id: string`

        - `user_agent: string`

      - `ScimDirectorySyncActor object`

        - `type: optional "scim_directory_sync_actor"`

          default: scim_directory_sync_actor

        - `directory_id: string`

        - `workos_event_id: string`

        - `idp_connection_type: optional string or null`

      - `FederatedIdentityActor object`

        A federated external workload authenticated via a verified OIDC token.

        Carries the verified issuer, subject, and audience claims from the
        presented JWT.

        - `type: optional "federated_identity_actor"`

          default: federated_identity_actor

        - `issuer: string`

        - `subject: string`

        - `audience: optional array of string`

        - `ip_address: optional string or null`

        - `user_agent: optional string or null`

      - `FederatedActor object`

        An external identity asserted by a trusted provider — a cloud-provider
        gateway or a customer-registered federation issuer — acting without an
        Anthropic-provisioned account or service account.

        - `type: optional "federated_actor"`

          default: federated_actor

        - `provider: Aws or Azure or Gcp or Oidc`

          - `Aws object`

            Asserting party: the AWS account the organization is bound to.

            - `type: optional "aws"`

              default: aws

            - `account_id: string`

            - `signed_principal: string`

              The AWS-signed ARN of the IAM principal that requested the token.

          - `Azure object`

            Asserting party: the Azure subscription the organization is bound to.

            - `type: optional "azure"`

              default: azure

            - `subscription_id: string`

          - `Gcp object`

            Asserting party: the GCP project the organization is bound to.

            - `type: optional "gcp"`

              default: gcp

            - `project_number: string`

          - `Oidc object`

            Asserting party: a customer-registered OIDC federation issuer.

            - `type: optional "oidc"`

              default: oidc

            - `issuer: optional string or null`

              The federation issuer's URL. Null when the presented credential failed verification.

        - `ip_address: optional string or null`

        - `subject: optional string or null`

          The provider's verified identifier for the caller; its form depends on the provider.

        - `user_agent: optional string or null`

      - `AttestedDeviceActor object`

        An attested mobile device authenticated via Apple App Attest.

        - `type: optional "attested_device_actor"`

          default: attested_device_actor

        - `external_client_id: string`

        - `kid_hash: string`

        - `ip_address: optional string or null`

        - `user_agent: optional string or null`

    - `id: optional string`

      Unique identifier for the activity e.g. 'activity_abcd1234'

    - `created_at: optional string`

      When this activity occurred.

      format: date-time

    - `organization_id: optional string or null`

      Organization ID this activity is associated with

    - `organization_uuid: optional string or null`

      Organization UUID where the activity occurred. Null when the activity is not tied to an organization (for example, login and logout events or calls to the Compliance API).

    - `share_id: optional string or null`

  - `SessionShareCreated object`

    Session share was created.

    - `type: optional "session_share_created"`

      default: session_share_created

    - `actor: APIActor or UserActor or UnauthenticatedUserActor or 9 more`

      - `APIActor object`

        - `type: optional "api_actor"`

          default: api_actor

        - `api_key_id: string`

        - `ip_address: string`

        - `user_agent: string`

      - `UserActor object`

        - `type: optional "user_actor"`

          default: user_actor

        - `email_address: string`

          format: email

        - `ip_address: string`

        - `user_agent: string`

        - `user_id: string`

      - `UnauthenticatedUserActor object`

        - `type: optional "unauthenticated_user_actor"`

          default: unauthenticated_user_actor

        - `ip_address: string`

        - `user_agent: string`

        - `unauthenticated_email_address: optional string or null`

          format: email

      - `AnthropicActor object`

        - `type: optional "anthropic_actor"`

          default: anthropic_actor

        - `email_address: optional string or null`

          format: email

      - `SystemActor object`

        Automated background processing performed by Anthropic systems, acting
        without a user or customer credential.

        - `type: optional "system_actor"`

          default: system_actor

        - `service: optional string or null`

          Name of the automated process that performed the action, when known.

      - `AgentActor object`

        An agent acting under its own identity rather than a user's.

        - `type: optional "agent_actor"`

          default: agent_actor

        - `agent_id: string`

          The agent's ID, such as "cagt_01HX...".

      - `AdminAPIKeyActor object`

        - `type: optional "admin_api_key_actor"`

          default: admin_api_key_actor

        - `admin_api_key_id: string`

        - `ip_address: string`

        - `user_agent: string`

      - `ServiceAccountActor object`

        - `type: optional "service_account_actor"`

          default: service_account_actor

        - `ip_address: string`

        - `service_account_id: string`

        - `user_agent: string`

      - `ScimDirectorySyncActor object`

        - `type: optional "scim_directory_sync_actor"`

          default: scim_directory_sync_actor

        - `directory_id: string`

        - `workos_event_id: string`

        - `idp_connection_type: optional string or null`

      - `FederatedIdentityActor object`

        A federated external workload authenticated via a verified OIDC token.

        Carries the verified issuer, subject, and audience claims from the
        presented JWT.

        - `type: optional "federated_identity_actor"`

          default: federated_identity_actor

        - `issuer: string`

        - `subject: string`

        - `audience: optional array of string`

        - `ip_address: optional string or null`

        - `user_agent: optional string or null`

      - `FederatedActor object`

        An external identity asserted by a trusted provider — a cloud-provider
        gateway or a customer-registered federation issuer — acting without an
        Anthropic-provisioned account or service account.

        - `type: optional "federated_actor"`

          default: federated_actor

        - `provider: Aws or Azure or Gcp or Oidc`

          - `Aws object`

            Asserting party: the AWS account the organization is bound to.

            - `type: optional "aws"`

              default: aws

            - `account_id: string`

            - `signed_principal: string`

              The AWS-signed ARN of the IAM principal that requested the token.

          - `Azure object`

            Asserting party: the Azure subscription the organization is bound to.

            - `type: optional "azure"`

              default: azure

            - `subscription_id: string`

          - `Gcp object`

            Asserting party: the GCP project the organization is bound to.

            - `type: optional "gcp"`

              default: gcp

            - `project_number: string`

          - `Oidc object`

            Asserting party: a customer-registered OIDC federation issuer.

            - `type: optional "oidc"`

              default: oidc

            - `issuer: optional string or null`

              The federation issuer's URL. Null when the presented credential failed verification.

        - `ip_address: optional string or null`

        - `subject: optional string or null`

          The provider's verified identifier for the caller; its form depends on the provider.

        - `user_agent: optional string or null`

      - `AttestedDeviceActor object`

        An attested mobile device authenticated via Apple App Attest.

        - `type: optional "attested_device_actor"`

          default: attested_device_actor

        - `external_client_id: string`

        - `kid_hash: string`

        - `ip_address: optional string or null`

        - `user_agent: optional string or null`

    - `id: optional string`

      Unique identifier for the activity e.g. 'activity_abcd1234'

    - `access_level: optional string or null`

      Access level granted for the share.

    - `created_at: optional string`

      When this activity occurred.

      format: date-time

    - `organization_id: optional string or null`

      Organization ID this activity is associated with

    - `organization_uuid: optional string or null`

      Organization UUID where the activity occurred. Null when the activity is not tied to an organization (for example, login and logout events or calls to the Compliance API).

    - `share_id: optional string or null`

  - `SessionShareRevoked object`

    Session share was revoked.

    - `type: optional "session_share_revoked"`

      default: session_share_revoked

    - `actor: APIActor or UserActor or UnauthenticatedUserActor or 9 more`

      - `APIActor object`

        - `type: optional "api_actor"`

          default: api_actor

        - `api_key_id: string`

        - `ip_address: string`

        - `user_agent: string`

      - `UserActor object`

        - `type: optional "user_actor"`

          default: user_actor

        - `email_address: string`

          format: email

        - `ip_address: string`

        - `user_agent: string`

        - `user_id: string`

      - `UnauthenticatedUserActor object`

        - `type: optional "unauthenticated_user_actor"`

          default: unauthenticated_user_actor

        - `ip_address: string`

        - `user_agent: string`

        - `unauthenticated_email_address: optional string or null`

          format: email

      - `AnthropicActor object`

        - `type: optional "anthropic_actor"`

          default: anthropic_actor

        - `email_address: optional string or null`

          format: email

      - `SystemActor object`

        Automated background processing performed by Anthropic systems, acting
        without a user or customer credential.

        - `type: optional "system_actor"`

          default: system_actor

        - `service: optional string or null`

          Name of the automated process that performed the action, when known.

      - `AgentActor object`

        An agent acting under its own identity rather than a user's.

        - `type: optional "agent_actor"`

          default: agent_actor

        - `agent_id: string`

          The agent's ID, such as "cagt_01HX...".

      - `AdminAPIKeyActor object`

        - `type: optional "admin_api_key_actor"`

          default: admin_api_key_actor

        - `admin_api_key_id: string`

        - `ip_address: string`

        - `user_agent: string`

      - `ServiceAccountActor object`

        - `type: optional "service_account_actor"`

          default: service_account_actor

        - `ip_address: string`

        - `service_account_id: string`

        - `user_agent: string`

      - `ScimDirectorySyncActor object`

        - `type: optional "scim_directory_sync_actor"`

          default: scim_directory_sync_actor

        - `directory_id: string`

        - `workos_event_id: string`

        - `idp_connection_type: optional string or null`

      - `FederatedIdentityActor object`

        A federated external workload authenticated via a verified OIDC token.

        Carries the verified issuer, subject, and audience claims from the
        presented JWT.

        - `type: optional "federated_identity_actor"`

          default: federated_identity_actor

        - `issuer: string`

        - `subject: string`

        - `audience: optional array of string`

        - `ip_address: optional string or null`

        - `user_agent: optional string or null`

      - `FederatedActor object`

        An external identity asserted by a trusted provider — a cloud-provider
        gateway or a customer-registered federation issuer — acting without an
        Anthropic-provisioned account or service account.

        - `type: optional "federated_actor"`

          default: federated_actor

        - `provider: Aws or Azure or Gcp or Oidc`

          - `Aws object`

            Asserting party: the AWS account the organization is bound to.

            - `type: optional "aws"`

              default: aws

            - `account_id: string`

            - `signed_principal: string`

              The AWS-signed ARN of the IAM principal that requested the token.

          - `Azure object`

            Asserting party: the Azure subscription the organization is bound to.

            - `type: optional "azure"`

              default: azure

            - `subscription_id: string`

          - `Gcp object`

            Asserting party: the GCP project the organization is bound to.

            - `type: optional "gcp"`

              default: gcp

            - `project_number: string`

          - `Oidc object`

            Asserting party: a customer-registered OIDC federation issuer.

            - `type: optional "oidc"`

              default: oidc

            - `issuer: optional string or null`

              The federation issuer's URL. Null when the presented credential failed verification.

        - `ip_address: optional string or null`

        - `subject: optional string or null`

          The provider's verified identifier for the caller; its form depends on the provider.

        - `user_agent: optional string or null`

      - `AttestedDeviceActor object`

        An attested mobile device authenticated via Apple App Attest.

        - `type: optional "attested_device_actor"`

          default: attested_device_actor

        - `external_client_id: string`

        - `kid_hash: string`

        - `ip_address: optional string or null`

        - `user_agent: optional string or null`

    - `id: optional string`

      Unique identifier for the activity e.g. 'activity_abcd1234'

    - `created_at: optional string`

      When this activity occurred.

      format: date-time

    - `organization_id: optional string or null`

      Organization ID this activity is associated with

    - `organization_uuid: optional string or null`

      Organization UUID where the activity occurred. Null when the activity is not tied to an organization (for example, login and logout events or calls to the Compliance API).

    - `reason: optional string or null`

      Why the share was revoked.

    - `share_id: optional string or null`

  - `ClaudeSkillCreated object`

    Skill was created.

    For a skill that works as a plugin, claude_plugin_created is recorded
    instead.

    - `type: optional "claude_skill_created"`

      default: claude_skill_created

    - `actor: APIActor or UserActor or UnauthenticatedUserActor or 9 more`

      - `APIActor object`

        - `type: optional "api_actor"`

          default: api_actor

        - `api_key_id: string`

        - `ip_address: string`

        - `user_agent: string`

      - `UserActor object`

        - `type: optional "user_actor"`

          default: user_actor

        - `email_address: string`

          format: email

        - `ip_address: string`

        - `user_agent: string`

        - `user_id: string`

      - `UnauthenticatedUserActor object`

        - `type: optional "unauthenticated_user_actor"`

          default: unauthenticated_user_actor

        - `ip_address: string`

        - `user_agent: string`

        - `unauthenticated_email_address: optional string or null`

          format: email

      - `AnthropicActor object`

        - `type: optional "anthropic_actor"`

          default: anthropic_actor

        - `email_address: optional string or null`

          format: email

      - `SystemActor object`

        Automated background processing performed by Anthropic systems, acting
        without a user or customer credential.

        - `type: optional "system_actor"`

          default: system_actor

        - `service: optional string or null`

          Name of the automated process that performed the action, when known.

      - `AgentActor object`

        An agent acting under its own identity rather than a user's.

        - `type: optional "agent_actor"`

          default: agent_actor

        - `agent_id: string`

          The agent's ID, such as "cagt_01HX...".

      - `AdminAPIKeyActor object`

        - `type: optional "admin_api_key_actor"`

          default: admin_api_key_actor

        - `admin_api_key_id: string`

        - `ip_address: string`

        - `user_agent: string`

      - `ServiceAccountActor object`

        - `type: optional "service_account_actor"`

          default: service_account_actor

        - `ip_address: string`

        - `service_account_id: string`

        - `user_agent: string`

      - `ScimDirectorySyncActor object`

        - `type: optional "scim_directory_sync_actor"`

          default: scim_directory_sync_actor

        - `directory_id: string`

        - `workos_event_id: string`

        - `idp_connection_type: optional string or null`

      - `FederatedIdentityActor object`

        A federated external workload authenticated via a verified OIDC token.

        Carries the verified issuer, subject, and audience claims from the
        presented JWT.

        - `type: optional "federated_identity_actor"`

          default: federated_identity_actor

        - `issuer: string`

        - `subject: string`

        - `audience: optional array of string`

        - `ip_address: optional string or null`

        - `user_agent: optional string or null`

      - `FederatedActor object`

        An external identity asserted by a trusted provider — a cloud-provider
        gateway or a customer-registered federation issuer — acting without an
        Anthropic-provisioned account or service account.

        - `type: optional "federated_actor"`

          default: federated_actor

        - `provider: Aws or Azure or Gcp or Oidc`

          - `Aws object`

            Asserting party: the AWS account the organization is bound to.

            - `type: optional "aws"`

              default: aws

            - `account_id: string`

            - `signed_principal: string`

              The AWS-signed ARN of the IAM principal that requested the token.

          - `Azure object`

            Asserting party: the Azure subscription the organization is bound to.

            - `type: optional "azure"`

              default: azure

            - `subscription_id: string`

          - `Gcp object`

            Asserting party: the GCP project the organization is bound to.

            - `type: optional "gcp"`

              default: gcp

            - `project_number: string`

          - `Oidc object`

            Asserting party: a customer-registered OIDC federation issuer.

            - `type: optional "oidc"`

              default: oidc

            - `issuer: optional string or null`

              The federation issuer's URL. Null when the presented credential failed verification.

        - `ip_address: optional string or null`

        - `subject: optional string or null`

          The provider's verified identifier for the caller; its form depends on the provider.

        - `user_agent: optional string or null`

      - `AttestedDeviceActor object`

        An attested mobile device authenticated via Apple App Attest.

        - `type: optional "attested_device_actor"`

          default: attested_device_actor

        - `external_client_id: string`

        - `kid_hash: string`

        - `ip_address: optional string or null`

        - `user_agent: optional string or null`

    - `id: optional string`

      Unique identifier for the activity e.g. 'activity_abcd1234'

    - `created_at: optional string`

      When this activity occurred.

      format: date-time

    - `organization_id: optional string or null`

      Organization ID this activity is associated with

    - `organization_uuid: optional string or null`

      Organization UUID where the activity occurred. Null when the activity is not tied to an organization (for example, login and logout events or calls to the Compliance API).

    - `owner_user_id: optional string or null`

      The member who owns the skill; unset for an organization-owned skill.

    - `scope: optional "organization" or "personal" or "unspecified" or null`

      Whether the skill is the member's own or the organization's.

      - `"organization"`

      - `"personal"`

      - `"unspecified"`

    - `skill_id: optional string or null`

    - `skill_name: optional string or null`

    - `skill_version: optional string or null`

      Version of the skill that was created.

  - `ClaudeSkillDeleted object`

    Skill was deleted.

    For a skill that works as a plugin, claude_plugin_deleted is recorded
    instead.

    - `type: optional "claude_skill_deleted"`

      default: claude_skill_deleted

    - `actor: APIActor or UserActor or UnauthenticatedUserActor or 9 more`

      - `APIActor object`

        - `type: optional "api_actor"`

          default: api_actor

        - `api_key_id: string`

        - `ip_address: string`

        - `user_agent: string`

      - `UserActor object`

        - `type: optional "user_actor"`

          default: user_actor

        - `email_address: string`

          format: email

        - `ip_address: string`

        - `user_agent: string`

        - `user_id: string`

      - `UnauthenticatedUserActor object`

        - `type: optional "unauthenticated_user_actor"`

          default: unauthenticated_user_actor

        - `ip_address: string`

        - `user_agent: string`

        - `unauthenticated_email_address: optional string or null`

          format: email

      - `AnthropicActor object`

        - `type: optional "anthropic_actor"`

          default: anthropic_actor

        - `email_address: optional string or null`

          format: email

      - `SystemActor object`

        Automated background processing performed by Anthropic systems, acting
        without a user or customer credential.

        - `type: optional "system_actor"`

          default: system_actor

        - `service: optional string or null`

          Name of the automated process that performed the action, when known.

      - `AgentActor object`

        An agent acting under its own identity rather than a user's.

        - `type: optional "agent_actor"`

          default: agent_actor

        - `agent_id: string`

          The agent's ID, such as "cagt_01HX...".

      - `AdminAPIKeyActor object`

        - `type: optional "admin_api_key_actor"`

          default: admin_api_key_actor

        - `admin_api_key_id: string`

        - `ip_address: string`

        - `user_agent: string`

      - `ServiceAccountActor object`

        - `type: optional "service_account_actor"`

          default: service_account_actor

        - `ip_address: string`

        - `service_account_id: string`

        - `user_agent: string`

      - `ScimDirectorySyncActor object`

        - `type: optional "scim_directory_sync_actor"`

          default: scim_directory_sync_actor

        - `directory_id: string`

        - `workos_event_id: string`

        - `idp_connection_type: optional string or null`

      - `FederatedIdentityActor object`

        A federated external workload authenticated via a verified OIDC token.

        Carries the verified issuer, subject, and audience claims from the
        presented JWT.

        - `type: optional "federated_identity_actor"`

          default: federated_identity_actor

        - `issuer: string`

        - `subject: string`

        - `audience: optional array of string`

        - `ip_address: optional string or null`

        - `user_agent: optional string or null`

      - `FederatedActor object`

        An external identity asserted by a trusted provider — a cloud-provider
        gateway or a customer-registered federation issuer — acting without an
        Anthropic-provisioned account or service account.

        - `type: optional "federated_actor"`

          default: federated_actor

        - `provider: Aws or Azure or Gcp or Oidc`

          - `Aws object`

            Asserting party: the AWS account the organization is bound to.

            - `type: optional "aws"`

              default: aws

            - `account_id: string`

            - `signed_principal: string`

              The AWS-signed ARN of the IAM principal that requested the token.

          - `Azure object`

            Asserting party: the Azure subscription the organization is bound to.

            - `type: optional "azure"`

              default: azure

            - `subscription_id: string`

          - `Gcp object`

            Asserting party: the GCP project the organization is bound to.

            - `type: optional "gcp"`

              default: gcp

            - `project_number: string`

          - `Oidc object`

            Asserting party: a customer-registered OIDC federation issuer.

            - `type: optional "oidc"`

              default: oidc

            - `issuer: optional string or null`

              The federation issuer's URL. Null when the presented credential failed verification.

        - `ip_address: optional string or null`

        - `subject: optional string or null`

          The provider's verified identifier for the caller; its form depends on the provider.

        - `user_agent: optional string or null`

      - `AttestedDeviceActor object`

        An attested mobile device authenticated via Apple App Attest.

        - `type: optional "attested_device_actor"`

          default: attested_device_actor

        - `external_client_id: string`

        - `kid_hash: string`

        - `ip_address: optional string or null`

        - `user_agent: optional string or null`

    - `id: optional string`

      Unique identifier for the activity e.g. 'activity_abcd1234'

    - `created_at: optional string`

      When this activity occurred.

      format: date-time

    - `deleted_version_ids: optional array of string`

    - `organization_id: optional string or null`

      Organization ID this activity is associated with

    - `organization_uuid: optional string or null`

      Organization UUID where the activity occurred. Null when the activity is not tied to an organization (for example, login and logout events or calls to the Compliance API).

    - `owner_user_id: optional string or null`

      The member who owns the skill; unset for an organization-owned skill.

    - `scope: optional "organization" or "personal" or "unspecified" or null`

      Whether the skill is the member's own or the organization's.

      - `"organization"`

      - `"personal"`

      - `"unspecified"`

    - `skill_id: optional string or null`

    - `skill_name: optional string or null`

    - `skill_version: optional string or null`

      Latest version of the skill when it was deleted.

    - `versions_deleted: optional number or null`

      Set when the deletion removed the skill's versions in the same request (the public API's cascading skill delete): one consolidated record of what went with the skill, reconcilable against earlier version-created records, rather than one version-deleted activity per row. versions_deleted is the exact count; deleted_version_ids lists at most the newest 1000 (truncated when versions_deleted exceeds its length).

  - `ClaudeSkillDisabled object`

    User disabled a skill for their account.

    For a skill that works as a plugin, claude_plugin_disabled is recorded
    instead.

    - `type: optional "claude_skill_disabled"`

      default: claude_skill_disabled

    - `actor: APIActor or UserActor or UnauthenticatedUserActor or 9 more`

      - `APIActor object`

        - `type: optional "api_actor"`

          default: api_actor

        - `api_key_id: string`

        - `ip_address: string`

        - `user_agent: string`

      - `UserActor object`

        - `type: optional "user_actor"`

          default: user_actor

        - `email_address: string`

          format: email

        - `ip_address: string`

        - `user_agent: string`

        - `user_id: string`

      - `UnauthenticatedUserActor object`

        - `type: optional "unauthenticated_user_actor"`

          default: unauthenticated_user_actor

        - `ip_address: string`

        - `user_agent: string`

        - `unauthenticated_email_address: optional string or null`

          format: email

      - `AnthropicActor object`

        - `type: optional "anthropic_actor"`

          default: anthropic_actor

        - `email_address: optional string or null`

          format: email

      - `SystemActor object`

        Automated background processing performed by Anthropic systems, acting
        without a user or customer credential.

        - `type: optional "system_actor"`

          default: system_actor

        - `service: optional string or null`

          Name of the automated process that performed the action, when known.

      - `AgentActor object`

        An agent acting under its own identity rather than a user's.

        - `type: optional "agent_actor"`

          default: agent_actor

        - `agent_id: string`

          The agent's ID, such as "cagt_01HX...".

      - `AdminAPIKeyActor object`

        - `type: optional "admin_api_key_actor"`

          default: admin_api_key_actor

        - `admin_api_key_id: string`

        - `ip_address: string`

        - `user_agent: string`

      - `ServiceAccountActor object`

        - `type: optional "service_account_actor"`

          default: service_account_actor

        - `ip_address: string`

        - `service_account_id: string`

        - `user_agent: string`

      - `ScimDirectorySyncActor object`

        - `type: optional "scim_directory_sync_actor"`

          default: scim_directory_sync_actor

        - `directory_id: string`

        - `workos_event_id: string`

        - `idp_connection_type: optional string or null`

      - `FederatedIdentityActor object`

        A federated external workload authenticated via a verified OIDC token.

        Carries the verified issuer, subject, and audience claims from the
        presented JWT.

        - `type: optional "federated_identity_actor"`

          default: federated_identity_actor

        - `issuer: string`

        - `subject: string`

        - `audience: optional array of string`

        - `ip_address: optional string or null`

        - `user_agent: optional string or null`

      - `FederatedActor object`

        An external identity asserted by a trusted provider — a cloud-provider
        gateway or a customer-registered federation issuer — acting without an
        Anthropic-provisioned account or service account.

        - `type: optional "federated_actor"`

          default: federated_actor

        - `provider: Aws or Azure or Gcp or Oidc`

          - `Aws object`

            Asserting party: the AWS account the organization is bound to.

            - `type: optional "aws"`

              default: aws

            - `account_id: string`

            - `signed_principal: string`

              The AWS-signed ARN of the IAM principal that requested the token.

          - `Azure object`

            Asserting party: the Azure subscription the organization is bound to.

            - `type: optional "azure"`

              default: azure

            - `subscription_id: string`

          - `Gcp object`

            Asserting party: the GCP project the organization is bound to.

            - `type: optional "gcp"`

              default: gcp

            - `project_number: string`

          - `Oidc object`

            Asserting party: a customer-registered OIDC federation issuer.

            - `type: optional "oidc"`

              default: oidc

            - `issuer: optional string or null`

              The federation issuer's URL. Null when the presented credential failed verification.

        - `ip_address: optional string or null`

        - `subject: optional string or null`

          The provider's verified identifier for the caller; its form depends on the provider.

        - `user_agent: optional string or null`

      - `AttestedDeviceActor object`

        An attested mobile device authenticated via Apple App Attest.

        - `type: optional "attested_device_actor"`

          default: attested_device_actor

        - `external_client_id: string`

        - `kid_hash: string`

        - `ip_address: optional string or null`

        - `user_agent: optional string or null`

    - `id: optional string`

      Unique identifier for the activity e.g. 'activity_abcd1234'

    - `created_at: optional string`

      When this activity occurred.

      format: date-time

    - `organization_id: optional string or null`

      Organization ID this activity is associated with

    - `organization_uuid: optional string or null`

      Organization UUID where the activity occurred. Null when the activity is not tied to an organization (for example, login and logout events or calls to the Compliance API).

    - `skill_id: optional string or null`

    - `skill_name: optional string or null`

  - `ClaudeSkillEnabled object`

    User enabled a skill for their account.

    For a skill that works as a plugin, claude_plugin_enabled is recorded
    instead.

    - `type: optional "claude_skill_enabled"`

      default: claude_skill_enabled

    - `actor: APIActor or UserActor or UnauthenticatedUserActor or 9 more`

      - `APIActor object`

        - `type: optional "api_actor"`

          default: api_actor

        - `api_key_id: string`

        - `ip_address: string`

        - `user_agent: string`

      - `UserActor object`

        - `type: optional "user_actor"`

          default: user_actor

        - `email_address: string`

          format: email

        - `ip_address: string`

        - `user_agent: string`

        - `user_id: string`

      - `UnauthenticatedUserActor object`

        - `type: optional "unauthenticated_user_actor"`

          default: unauthenticated_user_actor

        - `ip_address: string`

        - `user_agent: string`

        - `unauthenticated_email_address: optional string or null`

          format: email

      - `AnthropicActor object`

        - `type: optional "anthropic_actor"`

          default: anthropic_actor

        - `email_address: optional string or null`

          format: email

      - `SystemActor object`

        Automated background processing performed by Anthropic systems, acting
        without a user or customer credential.

        - `type: optional "system_actor"`

          default: system_actor

        - `service: optional string or null`

          Name of the automated process that performed the action, when known.

      - `AgentActor object`

        An agent acting under its own identity rather than a user's.

        - `type: optional "agent_actor"`

          default: agent_actor

        - `agent_id: string`

          The agent's ID, such as "cagt_01HX...".

      - `AdminAPIKeyActor object`

        - `type: optional "admin_api_key_actor"`

          default: admin_api_key_actor

        - `admin_api_key_id: string`

        - `ip_address: string`

        - `user_agent: string`

      - `ServiceAccountActor object`

        - `type: optional "service_account_actor"`

          default: service_account_actor

        - `ip_address: string`

        - `service_account_id: string`

        - `user_agent: string`

      - `ScimDirectorySyncActor object`

        - `type: optional "scim_directory_sync_actor"`

          default: scim_directory_sync_actor

        - `directory_id: string`

        - `workos_event_id: string`

        - `idp_connection_type: optional string or null`

      - `FederatedIdentityActor object`

        A federated external workload authenticated via a verified OIDC token.

        Carries the verified issuer, subject, and audience claims from the
        presented JWT.

        - `type: optional "federated_identity_actor"`

          default: federated_identity_actor

        - `issuer: string`

        - `subject: string`

        - `audience: optional array of string`

        - `ip_address: optional string or null`

        - `user_agent: optional string or null`

      - `FederatedActor object`

        An external identity asserted by a trusted provider — a cloud-provider
        gateway or a customer-registered federation issuer — acting without an
        Anthropic-provisioned account or service account.

        - `type: optional "federated_actor"`

          default: federated_actor

        - `provider: Aws or Azure or Gcp or Oidc`

          - `Aws object`

            Asserting party: the AWS account the organization is bound to.

            - `type: optional "aws"`

              default: aws

            - `account_id: string`

            - `signed_principal: string`

              The AWS-signed ARN of the IAM principal that requested the token.

          - `Azure object`

            Asserting party: the Azure subscription the organization is bound to.

            - `type: optional "azure"`

              default: azure

            - `subscription_id: string`

          - `Gcp object`

            Asserting party: the GCP project the organization is bound to.

            - `type: optional "gcp"`

              default: gcp

            - `project_number: string`

          - `Oidc object`

            Asserting party: a customer-registered OIDC federation issuer.

            - `type: optional "oidc"`

              default: oidc

            - `issuer: optional string or null`

              The federation issuer's URL. Null when the presented credential failed verification.

        - `ip_address: optional string or null`

        - `subject: optional string or null`

          The provider's verified identifier for the caller; its form depends on the provider.

        - `user_agent: optional string or null`

      - `AttestedDeviceActor object`

        An attested mobile device authenticated via Apple App Attest.

        - `type: optional "attested_device_actor"`

          default: attested_device_actor

        - `external_client_id: string`

        - `kid_hash: string`

        - `ip_address: optional string or null`

        - `user_agent: optional string or null`

    - `id: optional string`

      Unique identifier for the activity e.g. 'activity_abcd1234'

    - `created_at: optional string`

      When this activity occurred.

      format: date-time

    - `organization_id: optional string or null`

      Organization ID this activity is associated with

    - `organization_uuid: optional string or null`

      Organization UUID where the activity occurred. Null when the activity is not tied to an organization (for example, login and logout events or calls to the Compliance API).

    - `skill_id: optional string or null`

    - `skill_name: optional string or null`

  - `ClaudeSkillReplaced object`

    Skill was replaced.

    For a skill that works as a plugin, claude_plugin_version_created is
    recorded instead.

    - `type: optional "claude_skill_replaced"`

      default: claude_skill_replaced

    - `actor: APIActor or UserActor or UnauthenticatedUserActor or 9 more`

      - `APIActor object`

        - `type: optional "api_actor"`

          default: api_actor

        - `api_key_id: string`

        - `ip_address: string`

        - `user_agent: string`

      - `UserActor object`

        - `type: optional "user_actor"`

          default: user_actor

        - `email_address: string`

          format: email

        - `ip_address: string`

        - `user_agent: string`

        - `user_id: string`

      - `UnauthenticatedUserActor object`

        - `type: optional "unauthenticated_user_actor"`

          default: unauthenticated_user_actor

        - `ip_address: string`

        - `user_agent: string`

        - `unauthenticated_email_address: optional string or null`

          format: email

      - `AnthropicActor object`

        - `type: optional "anthropic_actor"`

          default: anthropic_actor

        - `email_address: optional string or null`

          format: email

      - `SystemActor object`

        Automated background processing performed by Anthropic systems, acting
        without a user or customer credential.

        - `type: optional "system_actor"`

          default: system_actor

        - `service: optional string or null`

          Name of the automated process that performed the action, when known.

      - `AgentActor object`

        An agent acting under its own identity rather than a user's.

        - `type: optional "agent_actor"`

          default: agent_actor

        - `agent_id: string`

          The agent's ID, such as "cagt_01HX...".

      - `AdminAPIKeyActor object`

        - `type: optional "admin_api_key_actor"`

          default: admin_api_key_actor

        - `admin_api_key_id: string`

        - `ip_address: string`

        - `user_agent: string`

      - `ServiceAccountActor object`

        - `type: optional "service_account_actor"`

          default: service_account_actor

        - `ip_address: string`

        - `service_account_id: string`

        - `user_agent: string`

      - `ScimDirectorySyncActor object`

        - `type: optional "scim_directory_sync_actor"`

          default: scim_directory_sync_actor

        - `directory_id: string`

        - `workos_event_id: string`

        - `idp_connection_type: optional string or null`

      - `FederatedIdentityActor object`

        A federated external workload authenticated via a verified OIDC token.

        Carries the verified issuer, subject, and audience claims from the
        presented JWT.

        - `type: optional "federated_identity_actor"`

          default: federated_identity_actor

        - `issuer: string`

        - `subject: string`

        - `audience: optional array of string`

        - `ip_address: optional string or null`

        - `user_agent: optional string or null`

      - `FederatedActor object`

        An external identity asserted by a trusted provider — a cloud-provider
        gateway or a customer-registered federation issuer — acting without an
        Anthropic-provisioned account or service account.

        - `type: optional "federated_actor"`

          default: federated_actor

        - `provider: Aws or Azure or Gcp or Oidc`

          - `Aws object`

            Asserting party: the AWS account the organization is bound to.

            - `type: optional "aws"`

              default: aws

            - `account_id: string`

            - `signed_principal: string`

              The AWS-signed ARN of the IAM principal that requested the token.

          - `Azure object`

            Asserting party: the Azure subscription the organization is bound to.

            - `type: optional "azure"`

              default: azure

            - `subscription_id: string`

          - `Gcp object`

            Asserting party: the GCP project the organization is bound to.

            - `type: optional "gcp"`

              default: gcp

            - `project_number: string`

          - `Oidc object`

            Asserting party: a customer-registered OIDC federation issuer.

            - `type: optional "oidc"`

              default: oidc

            - `issuer: optional string or null`

              The federation issuer's URL. Null when the presented credential failed verification.

        - `ip_address: optional string or null`

        - `subject: optional string or null`

          The provider's verified identifier for the caller; its form depends on the provider.

        - `user_agent: optional string or null`

      - `AttestedDeviceActor object`

        An attested mobile device authenticated via Apple App Attest.

        - `type: optional "attested_device_actor"`

          default: attested_device_actor

        - `external_client_id: string`

        - `kid_hash: string`

        - `ip_address: optional string or null`

        - `user_agent: optional string or null`

    - `id: optional string`

      Unique identifier for the activity e.g. 'activity_abcd1234'

    - `created_at: optional string`

      When this activity occurred.

      format: date-time

    - `organization_id: optional string or null`

      Organization ID this activity is associated with

    - `organization_uuid: optional string or null`

      Organization UUID where the activity occurred. Null when the activity is not tied to an organization (for example, login and logout events or calls to the Compliance API).

    - `owner_user_id: optional string or null`

      The member who owns the skill; unset for an organization-owned skill.

    - `scope: optional "organization" or "personal" or "unspecified" or null`

      Whether the skill is the member's own or the organization's.

      - `"organization"`

      - `"personal"`

      - `"unspecified"`

    - `skill_id: optional string or null`

    - `skill_name: optional string or null`

    - `skill_version: optional string or null`

      Version of the skill after it was replaced.

  - `ClaudeSkillSecurityScanCompleted object`

    A security scan of a skill completed and produced a verdict.

    For a skill that works as a plugin, claude_plugin_security_scan_completed
    is recorded instead.

    - `type: optional "claude_skill_security_scan_completed"`

      default: claude_skill_security_scan_completed

    - `actor: APIActor or UserActor or UnauthenticatedUserActor or 9 more`

      - `APIActor object`

        - `type: optional "api_actor"`

          default: api_actor

        - `api_key_id: string`

        - `ip_address: string`

        - `user_agent: string`

      - `UserActor object`

        - `type: optional "user_actor"`

          default: user_actor

        - `email_address: string`

          format: email

        - `ip_address: string`

        - `user_agent: string`

        - `user_id: string`

      - `UnauthenticatedUserActor object`

        - `type: optional "unauthenticated_user_actor"`

          default: unauthenticated_user_actor

        - `ip_address: string`

        - `user_agent: string`

        - `unauthenticated_email_address: optional string or null`

          format: email

      - `AnthropicActor object`

        - `type: optional "anthropic_actor"`

          default: anthropic_actor

        - `email_address: optional string or null`

          format: email

      - `SystemActor object`

        Automated background processing performed by Anthropic systems, acting
        without a user or customer credential.

        - `type: optional "system_actor"`

          default: system_actor

        - `service: optional string or null`

          Name of the automated process that performed the action, when known.

      - `AgentActor object`

        An agent acting under its own identity rather than a user's.

        - `type: optional "agent_actor"`

          default: agent_actor

        - `agent_id: string`

          The agent's ID, such as "cagt_01HX...".

      - `AdminAPIKeyActor object`

        - `type: optional "admin_api_key_actor"`

          default: admin_api_key_actor

        - `admin_api_key_id: string`

        - `ip_address: string`

        - `user_agent: string`

      - `ServiceAccountActor object`

        - `type: optional "service_account_actor"`

          default: service_account_actor

        - `ip_address: string`

        - `service_account_id: string`

        - `user_agent: string`

      - `ScimDirectorySyncActor object`

        - `type: optional "scim_directory_sync_actor"`

          default: scim_directory_sync_actor

        - `directory_id: string`

        - `workos_event_id: string`

        - `idp_connection_type: optional string or null`

      - `FederatedIdentityActor object`

        A federated external workload authenticated via a verified OIDC token.

        Carries the verified issuer, subject, and audience claims from the
        presented JWT.

        - `type: optional "federated_identity_actor"`

          default: federated_identity_actor

        - `issuer: string`

        - `subject: string`

        - `audience: optional array of string`

        - `ip_address: optional string or null`

        - `user_agent: optional string or null`

      - `FederatedActor object`

        An external identity asserted by a trusted provider — a cloud-provider
        gateway or a customer-registered federation issuer — acting without an
        Anthropic-provisioned account or service account.

        - `type: optional "federated_actor"`

          default: federated_actor

        - `provider: Aws or Azure or Gcp or Oidc`

          - `Aws object`

            Asserting party: the AWS account the organization is bound to.

            - `type: optional "aws"`

              default: aws

            - `account_id: string`

            - `signed_principal: string`

              The AWS-signed ARN of the IAM principal that requested the token.

          - `Azure object`

            Asserting party: the Azure subscription the organization is bound to.

            - `type: optional "azure"`

              default: azure

            - `subscription_id: string`

          - `Gcp object`

            Asserting party: the GCP project the organization is bound to.

            - `type: optional "gcp"`

              default: gcp

            - `project_number: string`

          - `Oidc object`

            Asserting party: a customer-registered OIDC federation issuer.

            - `type: optional "oidc"`

              default: oidc

            - `issuer: optional string or null`

              The federation issuer's URL. Null when the presented credential failed verification.

        - `ip_address: optional string or null`

        - `subject: optional string or null`

          The provider's verified identifier for the caller; its form depends on the provider.

        - `user_agent: optional string or null`

      - `AttestedDeviceActor object`

        An attested mobile device authenticated via Apple App Attest.

        - `type: optional "attested_device_actor"`

          default: attested_device_actor

        - `external_client_id: string`

        - `kid_hash: string`

        - `ip_address: optional string or null`

        - `user_agent: optional string or null`

    - `scan_id: string`

      Identifier of the security scan.

    - `verdict: "fail" or "pass" or "unknown" or 2 more`

      Verdict the scan produced.

      - `"fail"`

      - `"pass"`

      - `"unknown"`

      - `"unspecified"`

      - `"warn"`

    - `id: optional string`

      Unique identifier for the activity e.g. 'activity_abcd1234'

    - `created_at: optional string`

      When this activity occurred.

      format: date-time

    - `organization_id: optional string or null`

      Organization ID this activity is associated with

    - `organization_uuid: optional string or null`

      Organization UUID where the activity occurred. Null when the activity is not tied to an organization (for example, login and logout events or calls to the Compliance API).

    - `skill_id: optional string or null`

      Identifier of the skill that was scanned.

    - `skill_name: optional string or null`

      Name of the skill that was scanned.

    - `skill_version: optional string or null`

      Version of the skill that was scanned.

  - `SlackWorkspaceClaimRevoked object`

    A Slack workspace or Enterprise Grid organization was disconnected from the organization for Claude in Slack.

    - `type: optional "slack_workspace_claim_revoked"`

      default: slack_workspace_claim_revoked

    - `actor: APIActor or UserActor or UnauthenticatedUserActor or 9 more`

      - `APIActor object`

        - `type: optional "api_actor"`

          default: api_actor

        - `api_key_id: string`

        - `ip_address: string`

        - `user_agent: string`

      - `UserActor object`

        - `type: optional "user_actor"`

          default: user_actor

        - `email_address: string`

          format: email

        - `ip_address: string`

        - `user_agent: string`

        - `user_id: string`

      - `UnauthenticatedUserActor object`

        - `type: optional "unauthenticated_user_actor"`

          default: unauthenticated_user_actor

        - `ip_address: string`

        - `user_agent: string`

        - `unauthenticated_email_address: optional string or null`

          format: email

      - `AnthropicActor object`

        - `type: optional "anthropic_actor"`

          default: anthropic_actor

        - `email_address: optional string or null`

          format: email

      - `SystemActor object`

        Automated background processing performed by Anthropic systems, acting
        without a user or customer credential.

        - `type: optional "system_actor"`

          default: system_actor

        - `service: optional string or null`

          Name of the automated process that performed the action, when known.

      - `AgentActor object`

        An agent acting under its own identity rather than a user's.

        - `type: optional "agent_actor"`

          default: agent_actor

        - `agent_id: string`

          The agent's ID, such as "cagt_01HX...".

      - `AdminAPIKeyActor object`

        - `type: optional "admin_api_key_actor"`

          default: admin_api_key_actor

        - `admin_api_key_id: string`

        - `ip_address: string`

        - `user_agent: string`

      - `ServiceAccountActor object`

        - `type: optional "service_account_actor"`

          default: service_account_actor

        - `ip_address: string`

        - `service_account_id: string`

        - `user_agent: string`

      - `ScimDirectorySyncActor object`

        - `type: optional "scim_directory_sync_actor"`

          default: scim_directory_sync_actor

        - `directory_id: string`

        - `workos_event_id: string`

        - `idp_connection_type: optional string or null`

      - `FederatedIdentityActor object`

        A federated external workload authenticated via a verified OIDC token.

        Carries the verified issuer, subject, and audience claims from the
        presented JWT.

        - `type: optional "federated_identity_actor"`

          default: federated_identity_actor

        - `issuer: string`

        - `subject: string`

        - `audience: optional array of string`

        - `ip_address: optional string or null`

        - `user_agent: optional string or null`

      - `FederatedActor object`

        An external identity asserted by a trusted provider — a cloud-provider
        gateway or a customer-registered federation issuer — acting without an
        Anthropic-provisioned account or service account.

        - `type: optional "federated_actor"`

          default: federated_actor

        - `provider: Aws or Azure or Gcp or Oidc`

          - `Aws object`

            Asserting party: the AWS account the organization is bound to.

            - `type: optional "aws"`

              default: aws

            - `account_id: string`

            - `signed_principal: string`

              The AWS-signed ARN of the IAM principal that requested the token.

          - `Azure object`

            Asserting party: the Azure subscription the organization is bound to.

            - `type: optional "azure"`

              default: azure

            - `subscription_id: string`

          - `Gcp object`

            Asserting party: the GCP project the organization is bound to.

            - `type: optional "gcp"`

              default: gcp

            - `project_number: string`

          - `Oidc object`

            Asserting party: a customer-registered OIDC federation issuer.

            - `type: optional "oidc"`

              default: oidc

            - `issuer: optional string or null`

              The federation issuer's URL. Null when the presented credential failed verification.

        - `ip_address: optional string or null`

        - `subject: optional string or null`

          The provider's verified identifier for the caller; its form depends on the provider.

        - `user_agent: optional string or null`

      - `AttestedDeviceActor object`

        An attested mobile device authenticated via Apple App Attest.

        - `type: optional "attested_device_actor"`

          default: attested_device_actor

        - `external_client_id: string`

        - `kid_hash: string`

        - `ip_address: optional string or null`

        - `user_agent: optional string or null`

    - `slack_team_id: string`

      Claim subject: a Slack team id for scope 'workspace', or an Enterprise Grid org id for scope 'enterprise_grid'. Use the scope field to tell which — never the value's prefix (legacy workspaces exist with E-prefixed team ids)

    - `id: optional string`

      Unique identifier for the activity e.g. 'activity_abcd1234'

    - `created_at: optional string`

      When this activity occurred.

      format: date-time

    - `organization_id: optional string or null`

      Organization ID this activity is associated with

    - `organization_uuid: optional string or null`

      Organization UUID where the activity occurred. Null when the activity is not tied to an organization (for example, login and logout events or calls to the Compliance API).

    - `scope: optional string or null`

      Blast radius of the revocation: 'workspace' for one Slack workspace, 'enterprise_grid' for every workspace in a Slack Enterprise Grid organization

  - `SlackWorkspaceClaimed object`

    A Slack workspace or Enterprise Grid organization was connected to the organization for Claude in Slack.

    - `type: optional "slack_workspace_claimed"`

      default: slack_workspace_claimed

    - `actor: APIActor or UserActor or UnauthenticatedUserActor or 9 more`

      - `APIActor object`

        - `type: optional "api_actor"`

          default: api_actor

        - `api_key_id: string`

        - `ip_address: string`

        - `user_agent: string`

      - `UserActor object`

        - `type: optional "user_actor"`

          default: user_actor

        - `email_address: string`

          format: email

        - `ip_address: string`

        - `user_agent: string`

        - `user_id: string`

      - `UnauthenticatedUserActor object`

        - `type: optional "unauthenticated_user_actor"`

          default: unauthenticated_user_actor

        - `ip_address: string`

        - `user_agent: string`

        - `unauthenticated_email_address: optional string or null`

          format: email

      - `AnthropicActor object`

        - `type: optional "anthropic_actor"`

          default: anthropic_actor

        - `email_address: optional string or null`

          format: email

      - `SystemActor object`

        Automated background processing performed by Anthropic systems, acting
        without a user or customer credential.

        - `type: optional "system_actor"`

          default: system_actor

        - `service: optional string or null`

          Name of the automated process that performed the action, when known.

      - `AgentActor object`

        An agent acting under its own identity rather than a user's.

        - `type: optional "agent_actor"`

          default: agent_actor

        - `agent_id: string`

          The agent's ID, such as "cagt_01HX...".

      - `AdminAPIKeyActor object`

        - `type: optional "admin_api_key_actor"`

          default: admin_api_key_actor

        - `admin_api_key_id: string`

        - `ip_address: string`

        - `user_agent: string`

      - `ServiceAccountActor object`

        - `type: optional "service_account_actor"`

          default: service_account_actor

        - `ip_address: string`

        - `service_account_id: string`

        - `user_agent: string`

      - `ScimDirectorySyncActor object`

        - `type: optional "scim_directory_sync_actor"`

          default: scim_directory_sync_actor

        - `directory_id: string`

        - `workos_event_id: string`

        - `idp_connection_type: optional string or null`

      - `FederatedIdentityActor object`

        A federated external workload authenticated via a verified OIDC token.

        Carries the verified issuer, subject, and audience claims from the
        presented JWT.

        - `type: optional "federated_identity_actor"`

          default: federated_identity_actor

        - `issuer: string`

        - `subject: string`

        - `audience: optional array of string`

        - `ip_address: optional string or null`

        - `user_agent: optional string or null`

      - `FederatedActor object`

        An external identity asserted by a trusted provider — a cloud-provider
        gateway or a customer-registered federation issuer — acting without an
        Anthropic-provisioned account or service account.

        - `type: optional "federated_actor"`

          default: federated_actor

        - `provider: Aws or Azure or Gcp or Oidc`

          - `Aws object`

            Asserting party: the AWS account the organization is bound to.

            - `type: optional "aws"`

              default: aws

            - `account_id: string`

            - `signed_principal: string`

              The AWS-signed ARN of the IAM principal that requested the token.

          - `Azure object`

            Asserting party: the Azure subscription the organization is bound to.

            - `type: optional "azure"`

              default: azure

            - `subscription_id: string`

          - `Gcp object`

            Asserting party: the GCP project the organization is bound to.

            - `type: optional "gcp"`

              default: gcp

            - `project_number: string`

          - `Oidc object`

            Asserting party: a customer-registered OIDC federation issuer.

            - `type: optional "oidc"`

              default: oidc

            - `issuer: optional string or null`

              The federation issuer's URL. Null when the presented credential failed verification.

        - `ip_address: optional string or null`

        - `subject: optional string or null`

          The provider's verified identifier for the caller; its form depends on the provider.

        - `user_agent: optional string or null`

      - `AttestedDeviceActor object`

        An attested mobile device authenticated via Apple App Attest.

        - `type: optional "attested_device_actor"`

          default: attested_device_actor

        - `external_client_id: string`

        - `kid_hash: string`

        - `ip_address: optional string or null`

        - `user_agent: optional string or null`

    - `slack_team_id: string`

      Claim subject: a Slack team id for scope 'workspace', or an Enterprise Grid org id for scope 'enterprise_grid'. Use the scope field to tell which — never the value's prefix (legacy workspaces exist with E-prefixed team ids)

    - `id: optional string`

      Unique identifier for the activity e.g. 'activity_abcd1234'

    - `created_at: optional string`

      When this activity occurred.

      format: date-time

    - `organization_id: optional string or null`

      Organization ID this activity is associated with

    - `organization_uuid: optional string or null`

      Organization UUID where the activity occurred. Null when the activity is not tied to an organization (for example, login and logout events or calls to the Compliance API).

    - `scope: optional string or null`

      Blast radius of the claim: 'workspace' for one Slack workspace, 'enterprise_grid' for every workspace in a Slack Enterprise Grid organization

  - `SocialLoginSucceeded object`

    A user successfully signed in with a social identity provider (Google, Apple, or Microsoft).

    - `type: optional "social_login_succeeded"`

      default: social_login_succeeded

    - `actor: APIActor or UserActor or UnauthenticatedUserActor or 9 more`

      - `APIActor object`

        - `type: optional "api_actor"`

          default: api_actor

        - `api_key_id: string`

        - `ip_address: string`

        - `user_agent: string`

      - `UserActor object`

        - `type: optional "user_actor"`

          default: user_actor

        - `email_address: string`

          format: email

        - `ip_address: string`

        - `user_agent: string`

        - `user_id: string`

      - `UnauthenticatedUserActor object`

        - `type: optional "unauthenticated_user_actor"`

          default: unauthenticated_user_actor

        - `ip_address: string`

        - `user_agent: string`

        - `unauthenticated_email_address: optional string or null`

          format: email

      - `AnthropicActor object`

        - `type: optional "anthropic_actor"`

          default: anthropic_actor

        - `email_address: optional string or null`

          format: email

      - `SystemActor object`

        Automated background processing performed by Anthropic systems, acting
        without a user or customer credential.

        - `type: optional "system_actor"`

          default: system_actor

        - `service: optional string or null`

          Name of the automated process that performed the action, when known.

      - `AgentActor object`

        An agent acting under its own identity rather than a user's.

        - `type: optional "agent_actor"`

          default: agent_actor

        - `agent_id: string`

          The agent's ID, such as "cagt_01HX...".

      - `AdminAPIKeyActor object`

        - `type: optional "admin_api_key_actor"`

          default: admin_api_key_actor

        - `admin_api_key_id: string`

        - `ip_address: string`

        - `user_agent: string`

      - `ServiceAccountActor object`

        - `type: optional "service_account_actor"`

          default: service_account_actor

        - `ip_address: string`

        - `service_account_id: string`

        - `user_agent: string`

      - `ScimDirectorySyncActor object`

        - `type: optional "scim_directory_sync_actor"`

          default: scim_directory_sync_actor

        - `directory_id: string`

        - `workos_event_id: string`

        - `idp_connection_type: optional string or null`

      - `FederatedIdentityActor object`

        A federated external workload authenticated via a verified OIDC token.

        Carries the verified issuer, subject, and audience claims from the
        presented JWT.

        - `type: optional "federated_identity_actor"`

          default: federated_identity_actor

        - `issuer: string`

        - `subject: string`

        - `audience: optional array of string`

        - `ip_address: optional string or null`

        - `user_agent: optional string or null`

      - `FederatedActor object`

        An external identity asserted by a trusted provider — a cloud-provider
        gateway or a customer-registered federation issuer — acting without an
        Anthropic-provisioned account or service account.

        - `type: optional "federated_actor"`

          default: federated_actor

        - `provider: Aws or Azure or Gcp or Oidc`

          - `Aws object`

            Asserting party: the AWS account the organization is bound to.

            - `type: optional "aws"`

              default: aws

            - `account_id: string`

            - `signed_principal: string`

              The AWS-signed ARN of the IAM principal that requested the token.

          - `Azure object`

            Asserting party: the Azure subscription the organization is bound to.

            - `type: optional "azure"`

              default: azure

            - `subscription_id: string`

          - `Gcp object`

            Asserting party: the GCP project the organization is bound to.

            - `type: optional "gcp"`

              default: gcp

            - `project_number: string`

          - `Oidc object`

            Asserting party: a customer-registered OIDC federation issuer.

            - `type: optional "oidc"`

              default: oidc

            - `issuer: optional string or null`

              The federation issuer's URL. Null when the presented credential failed verification.

        - `ip_address: optional string or null`

        - `subject: optional string or null`

          The provider's verified identifier for the caller; its form depends on the provider.

        - `user_agent: optional string or null`

      - `AttestedDeviceActor object`

        An attested mobile device authenticated via Apple App Attest.

        - `type: optional "attested_device_actor"`

          default: attested_device_actor

        - `external_client_id: string`

        - `kid_hash: string`

        - `ip_address: optional string or null`

        - `user_agent: optional string or null`

    - `provider: "apple" or "google" or "microsoft" or "unspecified"`

      The social identity provider the user signed in with: "google", "apple", or "microsoft".

      - `"apple"`

      - `"google"`

      - `"microsoft"`

      - `"unspecified"`

    - `id: optional string`

      Unique identifier for the activity e.g. 'activity_abcd1234'

    - `auth_method: optional "social" or "unspecified" or null`

      The method the user used to authenticate. May be absent on activities recorded before this field was introduced.

      - `"social"`

      - `"unspecified"`

    - `created_at: optional string`

      When this activity occurred.

      format: date-time

    - `mfa_method: optional "not_used" or "unspecified" or null`

      The second authentication factor performed during this login, if any. `null` when the second-factor status is not recorded on this event — for example, when authentication was delegated to an external identity provider and any second factor is not visible to Anthropic, or when this event is one step of a multistep login whose MFA is reported on another activity. May be absent on activities recorded before this field was introduced.

      - `"not_used"`

      - `"unspecified"`

    - `organization_id: optional string or null`

      Organization ID this activity is associated with

    - `organization_uuid: optional string or null`

      Organization UUID where the activity occurred. Null when the activity is not tied to an organization (for example, login and logout events or calls to the Compliance API).

  - `StepUpAuthenticationFailed object`

    An additional identity check failed.

    - `type: optional "step_up_authentication_failed"`

      default: step_up_authentication_failed

    - `actor: APIActor or UserActor or UnauthenticatedUserActor or 9 more`

      - `APIActor object`

        - `type: optional "api_actor"`

          default: api_actor

        - `api_key_id: string`

        - `ip_address: string`

        - `user_agent: string`

      - `UserActor object`

        - `type: optional "user_actor"`

          default: user_actor

        - `email_address: string`

          format: email

        - `ip_address: string`

        - `user_agent: string`

        - `user_id: string`

      - `UnauthenticatedUserActor object`

        - `type: optional "unauthenticated_user_actor"`

          default: unauthenticated_user_actor

        - `ip_address: string`

        - `user_agent: string`

        - `unauthenticated_email_address: optional string or null`

          format: email

      - `AnthropicActor object`

        - `type: optional "anthropic_actor"`

          default: anthropic_actor

        - `email_address: optional string or null`

          format: email

      - `SystemActor object`

        Automated background processing performed by Anthropic systems, acting
        without a user or customer credential.

        - `type: optional "system_actor"`

          default: system_actor

        - `service: optional string or null`

          Name of the automated process that performed the action, when known.

      - `AgentActor object`

        An agent acting under its own identity rather than a user's.

        - `type: optional "agent_actor"`

          default: agent_actor

        - `agent_id: string`

          The agent's ID, such as "cagt_01HX...".

      - `AdminAPIKeyActor object`

        - `type: optional "admin_api_key_actor"`

          default: admin_api_key_actor

        - `admin_api_key_id: string`

        - `ip_address: string`

        - `user_agent: string`

      - `ServiceAccountActor object`

        - `type: optional "service_account_actor"`

          default: service_account_actor

        - `ip_address: string`

        - `service_account_id: string`

        - `user_agent: string`

      - `ScimDirectorySyncActor object`

        - `type: optional "scim_directory_sync_actor"`

          default: scim_directory_sync_actor

        - `directory_id: string`

        - `workos_event_id: string`

        - `idp_connection_type: optional string or null`

      - `FederatedIdentityActor object`

        A federated external workload authenticated via a verified OIDC token.

        Carries the verified issuer, subject, and audience claims from the
        presented JWT.

        - `type: optional "federated_identity_actor"`

          default: federated_identity_actor

        - `issuer: string`

        - `subject: string`

        - `audience: optional array of string`

        - `ip_address: optional string or null`

        - `user_agent: optional string or null`

      - `FederatedActor object`

        An external identity asserted by a trusted provider — a cloud-provider
        gateway or a customer-registered federation issuer — acting without an
        Anthropic-provisioned account or service account.

        - `type: optional "federated_actor"`

          default: federated_actor

        - `provider: Aws or Azure or Gcp or Oidc`

          - `Aws object`

            Asserting party: the AWS account the organization is bound to.

            - `type: optional "aws"`

              default: aws

            - `account_id: string`

            - `signed_principal: string`

              The AWS-signed ARN of the IAM principal that requested the token.

          - `Azure object`

            Asserting party: the Azure subscription the organization is bound to.

            - `type: optional "azure"`

              default: azure

            - `subscription_id: string`

          - `Gcp object`

            Asserting party: the GCP project the organization is bound to.

            - `type: optional "gcp"`

              default: gcp

            - `project_number: string`

          - `Oidc object`

            Asserting party: a customer-registered OIDC federation issuer.

            - `type: optional "oidc"`

              default: oidc

            - `issuer: optional string or null`

              The federation issuer's URL. Null when the presented credential failed verification.

        - `ip_address: optional string or null`

        - `subject: optional string or null`

          The provider's verified identifier for the caller; its form depends on the provider.

        - `user_agent: optional string or null`

      - `AttestedDeviceActor object`

        An attested mobile device authenticated via Apple App Attest.

        - `type: optional "attested_device_actor"`

          default: attested_device_actor

        - `external_client_id: string`

        - `kid_hash: string`

        - `ip_address: optional string or null`

        - `user_agent: optional string or null`

    - `method: "device_key" or "unspecified" or "webauthn"`

      The verification method the user attempted.

      - `"device_key"`

      - `"unspecified"`

      - `"webauthn"`

    - `reason: "challenge_rejected" or "unspecified" or "verification_failed"`

      Why the attempt failed.

      - `"challenge_rejected"`

      - `"unspecified"`

      - `"verification_failed"`

    - `id: optional string`

      Unique identifier for the activity e.g. 'activity_abcd1234'

    - `created_at: optional string`

      When this activity occurred.

      format: date-time

    - `organization_id: optional string or null`

      Organization ID this activity is associated with

    - `organization_uuid: optional string or null`

      Organization UUID where the activity occurred. Null when the activity is not tied to an organization (for example, login and logout events or calls to the Compliance API).

    - `trusted_device_id: optional string or null`

      Identifier of the trusted device the attempt referenced, e.g. "tdev_...". Present only for the device key method.

  - `StepUpAuthenticationSucceeded object`

    The user completed an additional identity check to confirm a sensitive action.

    - `type: optional "step_up_authentication_succeeded"`

      default: step_up_authentication_succeeded

    - `actor: APIActor or UserActor or UnauthenticatedUserActor or 9 more`

      - `APIActor object`

        - `type: optional "api_actor"`

          default: api_actor

        - `api_key_id: string`

        - `ip_address: string`

        - `user_agent: string`

      - `UserActor object`

        - `type: optional "user_actor"`

          default: user_actor

        - `email_address: string`

          format: email

        - `ip_address: string`

        - `user_agent: string`

        - `user_id: string`

      - `UnauthenticatedUserActor object`

        - `type: optional "unauthenticated_user_actor"`

          default: unauthenticated_user_actor

        - `ip_address: string`

        - `user_agent: string`

        - `unauthenticated_email_address: optional string or null`

          format: email

      - `AnthropicActor object`

        - `type: optional "anthropic_actor"`

          default: anthropic_actor

        - `email_address: optional string or null`

          format: email

      - `SystemActor object`

        Automated background processing performed by Anthropic systems, acting
        without a user or customer credential.

        - `type: optional "system_actor"`

          default: system_actor

        - `service: optional string or null`

          Name of the automated process that performed the action, when known.

      - `AgentActor object`

        An agent acting under its own identity rather than a user's.

        - `type: optional "agent_actor"`

          default: agent_actor

        - `agent_id: string`

          The agent's ID, such as "cagt_01HX...".

      - `AdminAPIKeyActor object`

        - `type: optional "admin_api_key_actor"`

          default: admin_api_key_actor

        - `admin_api_key_id: string`

        - `ip_address: string`

        - `user_agent: string`

      - `ServiceAccountActor object`

        - `type: optional "service_account_actor"`

          default: service_account_actor

        - `ip_address: string`

        - `service_account_id: string`

        - `user_agent: string`

      - `ScimDirectorySyncActor object`

        - `type: optional "scim_directory_sync_actor"`

          default: scim_directory_sync_actor

        - `directory_id: string`

        - `workos_event_id: string`

        - `idp_connection_type: optional string or null`

      - `FederatedIdentityActor object`

        A federated external workload authenticated via a verified OIDC token.

        Carries the verified issuer, subject, and audience claims from the
        presented JWT.

        - `type: optional "federated_identity_actor"`

          default: federated_identity_actor

        - `issuer: string`

        - `subject: string`

        - `audience: optional array of string`

        - `ip_address: optional string or null`

        - `user_agent: optional string or null`

      - `FederatedActor object`

        An external identity asserted by a trusted provider — a cloud-provider
        gateway or a customer-registered federation issuer — acting without an
        Anthropic-provisioned account or service account.

        - `type: optional "federated_actor"`

          default: federated_actor

        - `provider: Aws or Azure or Gcp or Oidc`

          - `Aws object`

            Asserting party: the AWS account the organization is bound to.

            - `type: optional "aws"`

              default: aws

            - `account_id: string`

            - `signed_principal: string`

              The AWS-signed ARN of the IAM principal that requested the token.

          - `Azure object`

            Asserting party: the Azure subscription the organization is bound to.

            - `type: optional "azure"`

              default: azure

            - `subscription_id: string`

          - `Gcp object`

            Asserting party: the GCP project the organization is bound to.

            - `type: optional "gcp"`

              default: gcp

            - `project_number: string`

          - `Oidc object`

            Asserting party: a customer-registered OIDC federation issuer.

            - `type: optional "oidc"`

              default: oidc

            - `issuer: optional string or null`

              The federation issuer's URL. Null when the presented credential failed verification.

        - `ip_address: optional string or null`

        - `subject: optional string or null`

          The provider's verified identifier for the caller; its form depends on the provider.

        - `user_agent: optional string or null`

      - `AttestedDeviceActor object`

        An attested mobile device authenticated via Apple App Attest.

        - `type: optional "attested_device_actor"`

          default: attested_device_actor

        - `external_client_id: string`

        - `kid_hash: string`

        - `ip_address: optional string or null`

        - `user_agent: optional string or null`

    - `method: "device_key" or "unspecified" or "webauthn"`

      The verification method the user completed.

      - `"device_key"`

      - `"unspecified"`

      - `"webauthn"`

    - `id: optional string`

      Unique identifier for the activity e.g. 'activity_abcd1234'

    - `created_at: optional string`

      When this activity occurred.

      format: date-time

    - `organization_id: optional string or null`

      Organization ID this activity is associated with

    - `organization_uuid: optional string or null`

      Organization UUID where the activity occurred. Null when the activity is not tied to an organization (for example, login and logout events or calls to the Compliance API).

    - `trusted_device_id: optional string or null`

      Identifier of the trusted device used, e.g. "tdev_...". Present only for the device key method.

  - `StepUpCredentialEnrolled object`

    A user enrolled a passkey for confirming sensitive actions on their account.

    - `type: optional "step_up_credential_enrolled"`

      default: step_up_credential_enrolled

    - `actor: APIActor or UserActor or UnauthenticatedUserActor or 9 more`

      - `APIActor object`

        - `type: optional "api_actor"`

          default: api_actor

        - `api_key_id: string`

        - `ip_address: string`

        - `user_agent: string`

      - `UserActor object`

        - `type: optional "user_actor"`

          default: user_actor

        - `email_address: string`

          format: email

        - `ip_address: string`

        - `user_agent: string`

        - `user_id: string`

      - `UnauthenticatedUserActor object`

        - `type: optional "unauthenticated_user_actor"`

          default: unauthenticated_user_actor

        - `ip_address: string`

        - `user_agent: string`

        - `unauthenticated_email_address: optional string or null`

          format: email

      - `AnthropicActor object`

        - `type: optional "anthropic_actor"`

          default: anthropic_actor

        - `email_address: optional string or null`

          format: email

      - `SystemActor object`

        Automated background processing performed by Anthropic systems, acting
        without a user or customer credential.

        - `type: optional "system_actor"`

          default: system_actor

        - `service: optional string or null`

          Name of the automated process that performed the action, when known.

      - `AgentActor object`

        An agent acting under its own identity rather than a user's.

        - `type: optional "agent_actor"`

          default: agent_actor

        - `agent_id: string`

          The agent's ID, such as "cagt_01HX...".

      - `AdminAPIKeyActor object`

        - `type: optional "admin_api_key_actor"`

          default: admin_api_key_actor

        - `admin_api_key_id: string`

        - `ip_address: string`

        - `user_agent: string`

      - `ServiceAccountActor object`

        - `type: optional "service_account_actor"`

          default: service_account_actor

        - `ip_address: string`

        - `service_account_id: string`

        - `user_agent: string`

      - `ScimDirectorySyncActor object`

        - `type: optional "scim_directory_sync_actor"`

          default: scim_directory_sync_actor

        - `directory_id: string`

        - `workos_event_id: string`

        - `idp_connection_type: optional string or null`

      - `FederatedIdentityActor object`

        A federated external workload authenticated via a verified OIDC token.

        Carries the verified issuer, subject, and audience claims from the
        presented JWT.

        - `type: optional "federated_identity_actor"`

          default: federated_identity_actor

        - `issuer: string`

        - `subject: string`

        - `audience: optional array of string`

        - `ip_address: optional string or null`

        - `user_agent: optional string or null`

      - `FederatedActor object`

        An external identity asserted by a trusted provider — a cloud-provider
        gateway or a customer-registered federation issuer — acting without an
        Anthropic-provisioned account or service account.

        - `type: optional "federated_actor"`

          default: federated_actor

        - `provider: Aws or Azure or Gcp or Oidc`

          - `Aws object`

            Asserting party: the AWS account the organization is bound to.

            - `type: optional "aws"`

              default: aws

            - `account_id: string`

            - `signed_principal: string`

              The AWS-signed ARN of the IAM principal that requested the token.

          - `Azure object`

            Asserting party: the Azure subscription the organization is bound to.

            - `type: optional "azure"`

              default: azure

            - `subscription_id: string`

          - `Gcp object`

            Asserting party: the GCP project the organization is bound to.

            - `type: optional "gcp"`

              default: gcp

            - `project_number: string`

          - `Oidc object`

            Asserting party: a customer-registered OIDC federation issuer.

            - `type: optional "oidc"`

              default: oidc

            - `issuer: optional string or null`

              The federation issuer's URL. Null when the presented credential failed verification.

        - `ip_address: optional string or null`

        - `subject: optional string or null`

          The provider's verified identifier for the caller; its form depends on the provider.

        - `user_agent: optional string or null`

      - `AttestedDeviceActor object`

        An attested mobile device authenticated via Apple App Attest.

        - `type: optional "attested_device_actor"`

          default: attested_device_actor

        - `external_client_id: string`

        - `kid_hash: string`

        - `ip_address: optional string or null`

        - `user_agent: optional string or null`

    - `credential_id: string`

      Identifier of the enrolled credential, e.g. "sucr_...".

    - `id: optional string`

      Unique identifier for the activity e.g. 'activity_abcd1234'

    - `created_at: optional string`

      When this activity occurred.

      format: date-time

    - `organization_id: optional string or null`

      Organization ID this activity is associated with

    - `organization_uuid: optional string or null`

      Organization UUID where the activity occurred. Null when the activity is not tied to an organization (for example, login and logout events or calls to the Compliance API).

  - `StepUpCredentialRevoked object`

    A passkey for confirming sensitive actions was removed from a user's account.

    - `type: optional "step_up_credential_revoked"`

      default: step_up_credential_revoked

    - `actor: APIActor or UserActor or UnauthenticatedUserActor or 9 more`

      - `APIActor object`

        - `type: optional "api_actor"`

          default: api_actor

        - `api_key_id: string`

        - `ip_address: string`

        - `user_agent: string`

      - `UserActor object`

        - `type: optional "user_actor"`

          default: user_actor

        - `email_address: string`

          format: email

        - `ip_address: string`

        - `user_agent: string`

        - `user_id: string`

      - `UnauthenticatedUserActor object`

        - `type: optional "unauthenticated_user_actor"`

          default: unauthenticated_user_actor

        - `ip_address: string`

        - `user_agent: string`

        - `unauthenticated_email_address: optional string or null`

          format: email

      - `AnthropicActor object`

        - `type: optional "anthropic_actor"`

          default: anthropic_actor

        - `email_address: optional string or null`

          format: email

      - `SystemActor object`

        Automated background processing performed by Anthropic systems, acting
        without a user or customer credential.

        - `type: optional "system_actor"`

          default: system_actor

        - `service: optional string or null`

          Name of the automated process that performed the action, when known.

      - `AgentActor object`

        An agent acting under its own identity rather than a user's.

        - `type: optional "agent_actor"`

          default: agent_actor

        - `agent_id: string`

          The agent's ID, such as "cagt_01HX...".

      - `AdminAPIKeyActor object`

        - `type: optional "admin_api_key_actor"`

          default: admin_api_key_actor

        - `admin_api_key_id: string`

        - `ip_address: string`

        - `user_agent: string`

      - `ServiceAccountActor object`

        - `type: optional "service_account_actor"`

          default: service_account_actor

        - `ip_address: string`

        - `service_account_id: string`

        - `user_agent: string`

      - `ScimDirectorySyncActor object`

        - `type: optional "scim_directory_sync_actor"`

          default: scim_directory_sync_actor

        - `directory_id: string`

        - `workos_event_id: string`

        - `idp_connection_type: optional string or null`

      - `FederatedIdentityActor object`

        A federated external workload authenticated via a verified OIDC token.

        Carries the verified issuer, subject, and audience claims from the
        presented JWT.

        - `type: optional "federated_identity_actor"`

          default: federated_identity_actor

        - `issuer: string`

        - `subject: string`

        - `audience: optional array of string`

        - `ip_address: optional string or null`

        - `user_agent: optional string or null`

      - `FederatedActor object`

        An external identity asserted by a trusted provider — a cloud-provider
        gateway or a customer-registered federation issuer — acting without an
        Anthropic-provisioned account or service account.

        - `type: optional "federated_actor"`

          default: federated_actor

        - `provider: Aws or Azure or Gcp or Oidc`

          - `Aws object`

            Asserting party: the AWS account the organization is bound to.

            - `type: optional "aws"`

              default: aws

            - `account_id: string`

            - `signed_principal: string`

              The AWS-signed ARN of the IAM principal that requested the token.

          - `Azure object`

            Asserting party: the Azure subscription the organization is bound to.

            - `type: optional "azure"`

              default: azure

            - `subscription_id: string`

          - `Gcp object`

            Asserting party: the GCP project the organization is bound to.

            - `type: optional "gcp"`

              default: gcp

            - `project_number: string`

          - `Oidc object`

            Asserting party: a customer-registered OIDC federation issuer.

            - `type: optional "oidc"`

              default: oidc

            - `issuer: optional string or null`

              The federation issuer's URL. Null when the presented credential failed verification.

        - `ip_address: optional string or null`

        - `subject: optional string or null`

          The provider's verified identifier for the caller; its form depends on the provider.

        - `user_agent: optional string or null`

      - `AttestedDeviceActor object`

        An attested mobile device authenticated via Apple App Attest.

        - `type: optional "attested_device_actor"`

          default: attested_device_actor

        - `external_client_id: string`

        - `kid_hash: string`

        - `ip_address: optional string or null`

        - `user_agent: optional string or null`

    - `credential_id: string`

      Identifier of the removed credential, e.g. "sucr_...".

    - `id: optional string`

      Unique identifier for the activity e.g. 'activity_abcd1234'

    - `created_at: optional string`

      When this activity occurred.

      format: date-time

    - `organization_id: optional string or null`

      Organization ID this activity is associated with

    - `organization_uuid: optional string or null`

      Organization UUID where the activity occurred. Null when the activity is not tied to an organization (for example, login and logout events or calls to the Compliance API).

  - `SubscriptionCancellationScheduled object`

    Subscription cancellation was scheduled at end of billing period.

    - `type: optional "subscription_cancellation_scheduled"`

      default: subscription_cancellation_scheduled

    - `actor: APIActor or UserActor or UnauthenticatedUserActor or 9 more`

      - `APIActor object`

        - `type: optional "api_actor"`

          default: api_actor

        - `api_key_id: string`

        - `ip_address: string`

        - `user_agent: string`

      - `UserActor object`

        - `type: optional "user_actor"`

          default: user_actor

        - `email_address: string`

          format: email

        - `ip_address: string`

        - `user_agent: string`

        - `user_id: string`

      - `UnauthenticatedUserActor object`

        - `type: optional "unauthenticated_user_actor"`

          default: unauthenticated_user_actor

        - `ip_address: string`

        - `user_agent: string`

        - `unauthenticated_email_address: optional string or null`

          format: email

      - `AnthropicActor object`

        - `type: optional "anthropic_actor"`

          default: anthropic_actor

        - `email_address: optional string or null`

          format: email

      - `SystemActor object`

        Automated background processing performed by Anthropic systems, acting
        without a user or customer credential.

        - `type: optional "system_actor"`

          default: system_actor

        - `service: optional string or null`

          Name of the automated process that performed the action, when known.

      - `AgentActor object`

        An agent acting under its own identity rather than a user's.

        - `type: optional "agent_actor"`

          default: agent_actor

        - `agent_id: string`

          The agent's ID, such as "cagt_01HX...".

      - `AdminAPIKeyActor object`

        - `type: optional "admin_api_key_actor"`

          default: admin_api_key_actor

        - `admin_api_key_id: string`

        - `ip_address: string`

        - `user_agent: string`

      - `ServiceAccountActor object`

        - `type: optional "service_account_actor"`

          default: service_account_actor

        - `ip_address: string`

        - `service_account_id: string`

        - `user_agent: string`

      - `ScimDirectorySyncActor object`

        - `type: optional "scim_directory_sync_actor"`

          default: scim_directory_sync_actor

        - `directory_id: string`

        - `workos_event_id: string`

        - `idp_connection_type: optional string or null`

      - `FederatedIdentityActor object`

        A federated external workload authenticated via a verified OIDC token.

        Carries the verified issuer, subject, and audience claims from the
        presented JWT.

        - `type: optional "federated_identity_actor"`

          default: federated_identity_actor

        - `issuer: string`

        - `subject: string`

        - `audience: optional array of string`

        - `ip_address: optional string or null`

        - `user_agent: optional string or null`

      - `FederatedActor object`

        An external identity asserted by a trusted provider — a cloud-provider
        gateway or a customer-registered federation issuer — acting without an
        Anthropic-provisioned account or service account.

        - `type: optional "federated_actor"`

          default: federated_actor

        - `provider: Aws or Azure or Gcp or Oidc`

          - `Aws object`

            Asserting party: the AWS account the organization is bound to.

            - `type: optional "aws"`

              default: aws

            - `account_id: string`

            - `signed_principal: string`

              The AWS-signed ARN of the IAM principal that requested the token.

          - `Azure object`

            Asserting party: the Azure subscription the organization is bound to.

            - `type: optional "azure"`

              default: azure

            - `subscription_id: string`

          - `Gcp object`

            Asserting party: the GCP project the organization is bound to.

            - `type: optional "gcp"`

              default: gcp

            - `project_number: string`

          - `Oidc object`

            Asserting party: a customer-registered OIDC federation issuer.

            - `type: optional "oidc"`

              default: oidc

            - `issuer: optional string or null`

              The federation issuer's URL. Null when the presented credential failed verification.

        - `ip_address: optional string or null`

        - `subject: optional string or null`

          The provider's verified identifier for the caller; its form depends on the provider.

        - `user_agent: optional string or null`

      - `AttestedDeviceActor object`

        An attested mobile device authenticated via Apple App Attest.

        - `type: optional "attested_device_actor"`

          default: attested_device_actor

        - `external_client_id: string`

        - `kid_hash: string`

        - `ip_address: optional string or null`

        - `user_agent: optional string or null`

    - `id: optional string`

      Unique identifier for the activity e.g. 'activity_abcd1234'

    - `created_at: optional string`

      When this activity occurred.

      format: date-time

    - `organization_id: optional string or null`

      Organization ID this activity is associated with

    - `organization_uuid: optional string or null`

      Organization UUID where the activity occurred. Null when the activity is not tied to an organization (for example, login and logout events or calls to the Compliance API).

  - `SubscriptionQuantityUpdated object`

    Contracted subscription seat quantity was updated.

    - `type: optional "subscription_quantity_updated"`

      default: subscription_quantity_updated

    - `actor: APIActor or UserActor or UnauthenticatedUserActor or 9 more`

      - `APIActor object`

        - `type: optional "api_actor"`

          default: api_actor

        - `api_key_id: string`

        - `ip_address: string`

        - `user_agent: string`

      - `UserActor object`

        - `type: optional "user_actor"`

          default: user_actor

        - `email_address: string`

          format: email

        - `ip_address: string`

        - `user_agent: string`

        - `user_id: string`

      - `UnauthenticatedUserActor object`

        - `type: optional "unauthenticated_user_actor"`

          default: unauthenticated_user_actor

        - `ip_address: string`

        - `user_agent: string`

        - `unauthenticated_email_address: optional string or null`

          format: email

      - `AnthropicActor object`

        - `type: optional "anthropic_actor"`

          default: anthropic_actor

        - `email_address: optional string or null`

          format: email

      - `SystemActor object`

        Automated background processing performed by Anthropic systems, acting
        without a user or customer credential.

        - `type: optional "system_actor"`

          default: system_actor

        - `service: optional string or null`

          Name of the automated process that performed the action, when known.

      - `AgentActor object`

        An agent acting under its own identity rather than a user's.

        - `type: optional "agent_actor"`

          default: agent_actor

        - `agent_id: string`

          The agent's ID, such as "cagt_01HX...".

      - `AdminAPIKeyActor object`

        - `type: optional "admin_api_key_actor"`

          default: admin_api_key_actor

        - `admin_api_key_id: string`

        - `ip_address: string`

        - `user_agent: string`

      - `ServiceAccountActor object`

        - `type: optional "service_account_actor"`

          default: service_account_actor

        - `ip_address: string`

        - `service_account_id: string`

        - `user_agent: string`

      - `ScimDirectorySyncActor object`

        - `type: optional "scim_directory_sync_actor"`

          default: scim_directory_sync_actor

        - `directory_id: string`

        - `workos_event_id: string`

        - `idp_connection_type: optional string or null`

      - `FederatedIdentityActor object`

        A federated external workload authenticated via a verified OIDC token.

        Carries the verified issuer, subject, and audience claims from the
        presented JWT.

        - `type: optional "federated_identity_actor"`

          default: federated_identity_actor

        - `issuer: string`

        - `subject: string`

        - `audience: optional array of string`

        - `ip_address: optional string or null`

        - `user_agent: optional string or null`

      - `FederatedActor object`

        An external identity asserted by a trusted provider — a cloud-provider
        gateway or a customer-registered federation issuer — acting without an
        Anthropic-provisioned account or service account.

        - `type: optional "federated_actor"`

          default: federated_actor

        - `provider: Aws or Azure or Gcp or Oidc`

          - `Aws object`

            Asserting party: the AWS account the organization is bound to.

            - `type: optional "aws"`

              default: aws

            - `account_id: string`

            - `signed_principal: string`

              The AWS-signed ARN of the IAM principal that requested the token.

          - `Azure object`

            Asserting party: the Azure subscription the organization is bound to.

            - `type: optional "azure"`

              default: azure

            - `subscription_id: string`

          - `Gcp object`

            Asserting party: the GCP project the organization is bound to.

            - `type: optional "gcp"`

              default: gcp

            - `project_number: string`

          - `Oidc object`

            Asserting party: a customer-registered OIDC federation issuer.

            - `type: optional "oidc"`

              default: oidc

            - `issuer: optional string or null`

              The federation issuer's URL. Null when the presented credential failed verification.

        - `ip_address: optional string or null`

        - `subject: optional string or null`

          The provider's verified identifier for the caller; its form depends on the provider.

        - `user_agent: optional string or null`

      - `AttestedDeviceActor object`

        An attested mobile device authenticated via Apple App Attest.

        - `type: optional "attested_device_actor"`

          default: attested_device_actor

        - `external_client_id: string`

        - `kid_hash: string`

        - `ip_address: optional string or null`

        - `user_agent: optional string or null`

    - `added_seats: number`

      The number of seats added by this change.

    - `new_quantity: number`

      The contracted seat quantity after this change.

    - `id: optional string`

      Unique identifier for the activity e.g. 'activity_abcd1234'

    - `created_at: optional string`

      When this activity occurred.

      format: date-time

    - `organization_id: optional string or null`

      Organization ID this activity is associated with

    - `organization_uuid: optional string or null`

      Organization UUID where the activity occurred. Null when the activity is not tied to an organization (for example, login and logout events or calls to the Compliance API).

    - `previous_quantity: optional number or null`

      The contracted seat quantity before this change.

  - `SubscriptionRenewed object`

    A subscription was renewed.

    - `type: optional "subscription_renewed"`

      default: subscription_renewed

    - `actor: APIActor or UserActor or UnauthenticatedUserActor or 9 more`

      - `APIActor object`

        - `type: optional "api_actor"`

          default: api_actor

        - `api_key_id: string`

        - `ip_address: string`

        - `user_agent: string`

      - `UserActor object`

        - `type: optional "user_actor"`

          default: user_actor

        - `email_address: string`

          format: email

        - `ip_address: string`

        - `user_agent: string`

        - `user_id: string`

      - `UnauthenticatedUserActor object`

        - `type: optional "unauthenticated_user_actor"`

          default: unauthenticated_user_actor

        - `ip_address: string`

        - `user_agent: string`

        - `unauthenticated_email_address: optional string or null`

          format: email

      - `AnthropicActor object`

        - `type: optional "anthropic_actor"`

          default: anthropic_actor

        - `email_address: optional string or null`

          format: email

      - `SystemActor object`

        Automated background processing performed by Anthropic systems, acting
        without a user or customer credential.

        - `type: optional "system_actor"`

          default: system_actor

        - `service: optional string or null`

          Name of the automated process that performed the action, when known.

      - `AgentActor object`

        An agent acting under its own identity rather than a user's.

        - `type: optional "agent_actor"`

          default: agent_actor

        - `agent_id: string`

          The agent's ID, such as "cagt_01HX...".

      - `AdminAPIKeyActor object`

        - `type: optional "admin_api_key_actor"`

          default: admin_api_key_actor

        - `admin_api_key_id: string`

        - `ip_address: string`

        - `user_agent: string`

      - `ServiceAccountActor object`

        - `type: optional "service_account_actor"`

          default: service_account_actor

        - `ip_address: string`

        - `service_account_id: string`

        - `user_agent: string`

      - `ScimDirectorySyncActor object`

        - `type: optional "scim_directory_sync_actor"`

          default: scim_directory_sync_actor

        - `directory_id: string`

        - `workos_event_id: string`

        - `idp_connection_type: optional string or null`

      - `FederatedIdentityActor object`

        A federated external workload authenticated via a verified OIDC token.

        Carries the verified issuer, subject, and audience claims from the
        presented JWT.

        - `type: optional "federated_identity_actor"`

          default: federated_identity_actor

        - `issuer: string`

        - `subject: string`

        - `audience: optional array of string`

        - `ip_address: optional string or null`

        - `user_agent: optional string or null`

      - `FederatedActor object`

        An external identity asserted by a trusted provider — a cloud-provider
        gateway or a customer-registered federation issuer — acting without an
        Anthropic-provisioned account or service account.

        - `type: optional "federated_actor"`

          default: federated_actor

        - `provider: Aws or Azure or Gcp or Oidc`

          - `Aws object`

            Asserting party: the AWS account the organization is bound to.

            - `type: optional "aws"`

              default: aws

            - `account_id: string`

            - `signed_principal: string`

              The AWS-signed ARN of the IAM principal that requested the token.

          - `Azure object`

            Asserting party: the Azure subscription the organization is bound to.

            - `type: optional "azure"`

              default: azure

            - `subscription_id: string`

          - `Gcp object`

            Asserting party: the GCP project the organization is bound to.

            - `type: optional "gcp"`

              default: gcp

            - `project_number: string`

          - `Oidc object`

            Asserting party: a customer-registered OIDC federation issuer.

            - `type: optional "oidc"`

              default: oidc

            - `issuer: optional string or null`

              The federation issuer's URL. Null when the presented credential failed verification.

        - `ip_address: optional string or null`

        - `subject: optional string or null`

          The provider's verified identifier for the caller; its form depends on the provider.

        - `user_agent: optional string or null`

      - `AttestedDeviceActor object`

        An attested mobile device authenticated via Apple App Attest.

        - `type: optional "attested_device_actor"`

          default: attested_device_actor

        - `external_client_id: string`

        - `kid_hash: string`

        - `ip_address: optional string or null`

        - `user_agent: optional string or null`

    - `id: optional string`

      Unique identifier for the activity e.g. 'activity_abcd1234'

    - `billing_interval: optional string or null`

      Billing interval (e.g. monthly, annual).

    - `created_at: optional string`

      When this activity occurred.

      format: date-time

    - `organization_id: optional string or null`

      Organization ID this activity is associated with

    - `organization_uuid: optional string or null`

      Organization UUID where the activity occurred. Null when the activity is not tied to an organization (for example, login and logout events or calls to the Compliance API).

    - `plan_type: optional string or null`

      Plan type being renewed into (e.g. team).

  - `SubscriptionResumed object`

    A scheduled subscription cancellation was reversed.

    - `type: optional "subscription_resumed"`

      default: subscription_resumed

    - `actor: APIActor or UserActor or UnauthenticatedUserActor or 9 more`

      - `APIActor object`

        - `type: optional "api_actor"`

          default: api_actor

        - `api_key_id: string`

        - `ip_address: string`

        - `user_agent: string`

      - `UserActor object`

        - `type: optional "user_actor"`

          default: user_actor

        - `email_address: string`

          format: email

        - `ip_address: string`

        - `user_agent: string`

        - `user_id: string`

      - `UnauthenticatedUserActor object`

        - `type: optional "unauthenticated_user_actor"`

          default: unauthenticated_user_actor

        - `ip_address: string`

        - `user_agent: string`

        - `unauthenticated_email_address: optional string or null`

          format: email

      - `AnthropicActor object`

        - `type: optional "anthropic_actor"`

          default: anthropic_actor

        - `email_address: optional string or null`

          format: email

      - `SystemActor object`

        Automated background processing performed by Anthropic systems, acting
        without a user or customer credential.

        - `type: optional "system_actor"`

          default: system_actor

        - `service: optional string or null`

          Name of the automated process that performed the action, when known.

      - `AgentActor object`

        An agent acting under its own identity rather than a user's.

        - `type: optional "agent_actor"`

          default: agent_actor

        - `agent_id: string`

          The agent's ID, such as "cagt_01HX...".

      - `AdminAPIKeyActor object`

        - `type: optional "admin_api_key_actor"`

          default: admin_api_key_actor

        - `admin_api_key_id: string`

        - `ip_address: string`

        - `user_agent: string`

      - `ServiceAccountActor object`

        - `type: optional "service_account_actor"`

          default: service_account_actor

        - `ip_address: string`

        - `service_account_id: string`

        - `user_agent: string`

      - `ScimDirectorySyncActor object`

        - `type: optional "scim_directory_sync_actor"`

          default: scim_directory_sync_actor

        - `directory_id: string`

        - `workos_event_id: string`

        - `idp_connection_type: optional string or null`

      - `FederatedIdentityActor object`

        A federated external workload authenticated via a verified OIDC token.

        Carries the verified issuer, subject, and audience claims from the
        presented JWT.

        - `type: optional "federated_identity_actor"`

          default: federated_identity_actor

        - `issuer: string`

        - `subject: string`

        - `audience: optional array of string`

        - `ip_address: optional string or null`

        - `user_agent: optional string or null`

      - `FederatedActor object`

        An external identity asserted by a trusted provider — a cloud-provider
        gateway or a customer-registered federation issuer — acting without an
        Anthropic-provisioned account or service account.

        - `type: optional "federated_actor"`

          default: federated_actor

        - `provider: Aws or Azure or Gcp or Oidc`

          - `Aws object`

            Asserting party: the AWS account the organization is bound to.

            - `type: optional "aws"`

              default: aws

            - `account_id: string`

            - `signed_principal: string`

              The AWS-signed ARN of the IAM principal that requested the token.

          - `Azure object`

            Asserting party: the Azure subscription the organization is bound to.

            - `type: optional "azure"`

              default: azure

            - `subscription_id: string`

          - `Gcp object`

            Asserting party: the GCP project the organization is bound to.

            - `type: optional "gcp"`

              default: gcp

            - `project_number: string`

          - `Oidc object`

            Asserting party: a customer-registered OIDC federation issuer.

            - `type: optional "oidc"`

              default: oidc

            - `issuer: optional string or null`

              The federation issuer's URL. Null when the presented credential failed verification.

        - `ip_address: optional string or null`

        - `subject: optional string or null`

          The provider's verified identifier for the caller; its form depends on the provider.

        - `user_agent: optional string or null`

      - `AttestedDeviceActor object`

        An attested mobile device authenticated via Apple App Attest.

        - `type: optional "attested_device_actor"`

          default: attested_device_actor

        - `external_client_id: string`

        - `kid_hash: string`

        - `ip_address: optional string or null`

        - `user_agent: optional string or null`

    - `id: optional string`

      Unique identifier for the activity e.g. 'activity_abcd1234'

    - `created_at: optional string`

      When this activity occurred.

      format: date-time

    - `organization_id: optional string or null`

      Organization ID this activity is associated with

    - `organization_uuid: optional string or null`

      Organization UUID where the activity occurred. Null when the activity is not tied to an organization (for example, login and logout events or calls to the Compliance API).

  - `SubscriptionStarted object`

    A new subscription was created (Team or Enterprise).

    - `type: optional "subscription_started"`

      default: subscription_started

    - `actor: APIActor or UserActor or UnauthenticatedUserActor or 9 more`

      - `APIActor object`

        - `type: optional "api_actor"`

          default: api_actor

        - `api_key_id: string`

        - `ip_address: string`

        - `user_agent: string`

      - `UserActor object`

        - `type: optional "user_actor"`

          default: user_actor

        - `email_address: string`

          format: email

        - `ip_address: string`

        - `user_agent: string`

        - `user_id: string`

      - `UnauthenticatedUserActor object`

        - `type: optional "unauthenticated_user_actor"`

          default: unauthenticated_user_actor

        - `ip_address: string`

        - `user_agent: string`

        - `unauthenticated_email_address: optional string or null`

          format: email

      - `AnthropicActor object`

        - `type: optional "anthropic_actor"`

          default: anthropic_actor

        - `email_address: optional string or null`

          format: email

      - `SystemActor object`

        Automated background processing performed by Anthropic systems, acting
        without a user or customer credential.

        - `type: optional "system_actor"`

          default: system_actor

        - `service: optional string or null`

          Name of the automated process that performed the action, when known.

      - `AgentActor object`

        An agent acting under its own identity rather than a user's.

        - `type: optional "agent_actor"`

          default: agent_actor

        - `agent_id: string`

          The agent's ID, such as "cagt_01HX...".

      - `AdminAPIKeyActor object`

        - `type: optional "admin_api_key_actor"`

          default: admin_api_key_actor

        - `admin_api_key_id: string`

        - `ip_address: string`

        - `user_agent: string`

      - `ServiceAccountActor object`

        - `type: optional "service_account_actor"`

          default: service_account_actor

        - `ip_address: string`

        - `service_account_id: string`

        - `user_agent: string`

      - `ScimDirectorySyncActor object`

        - `type: optional "scim_directory_sync_actor"`

          default: scim_directory_sync_actor

        - `directory_id: string`

        - `workos_event_id: string`

        - `idp_connection_type: optional string or null`

      - `FederatedIdentityActor object`

        A federated external workload authenticated via a verified OIDC token.

        Carries the verified issuer, subject, and audience claims from the
        presented JWT.

        - `type: optional "federated_identity_actor"`

          default: federated_identity_actor

        - `issuer: string`

        - `subject: string`

        - `audience: optional array of string`

        - `ip_address: optional string or null`

        - `user_agent: optional string or null`

      - `FederatedActor object`

        An external identity asserted by a trusted provider — a cloud-provider
        gateway or a customer-registered federation issuer — acting without an
        Anthropic-provisioned account or service account.

        - `type: optional "federated_actor"`

          default: federated_actor

        - `provider: Aws or Azure or Gcp or Oidc`

          - `Aws object`

            Asserting party: the AWS account the organization is bound to.

            - `type: optional "aws"`

              default: aws

            - `account_id: string`

            - `signed_principal: string`

              The AWS-signed ARN of the IAM principal that requested the token.

          - `Azure object`

            Asserting party: the Azure subscription the organization is bound to.

            - `type: optional "azure"`

              default: azure

            - `subscription_id: string`

          - `Gcp object`

            Asserting party: the GCP project the organization is bound to.

            - `type: optional "gcp"`

              default: gcp

            - `project_number: string`

          - `Oidc object`

            Asserting party: a customer-registered OIDC federation issuer.

            - `type: optional "oidc"`

              default: oidc

            - `issuer: optional string or null`

              The federation issuer's URL. Null when the presented credential failed verification.

        - `ip_address: optional string or null`

        - `subject: optional string or null`

          The provider's verified identifier for the caller; its form depends on the provider.

        - `user_agent: optional string or null`

      - `AttestedDeviceActor object`

        An attested mobile device authenticated via Apple App Attest.

        - `type: optional "attested_device_actor"`

          default: attested_device_actor

        - `external_client_id: string`

        - `kid_hash: string`

        - `ip_address: optional string or null`

        - `user_agent: optional string or null`

    - `id: optional string`

      Unique identifier for the activity e.g. 'activity_abcd1234'

    - `billing_interval: optional string or null`

      Billing interval (e.g. monthly, annual).

    - `created_at: optional string`

      When this activity occurred.

      format: date-time

    - `organization_id: optional string or null`

      Organization ID this activity is associated with

    - `organization_uuid: optional string or null`

      Organization UUID where the activity occurred. Null when the activity is not tied to an organization (for example, login and logout events or calls to the Compliance API).

    - `plan_type: optional string or null`

      Type of subscription started (e.g. team, enterprise).

    - `seat_count: optional number or null`

      Number of seats purchased.

  - `SubscriptionUpgraded object`

    Subscription plan was upgraded (e.g. Team to Enterprise).

    - `type: optional "subscription_upgraded"`

      default: subscription_upgraded

    - `actor: APIActor or UserActor or UnauthenticatedUserActor or 9 more`

      - `APIActor object`

        - `type: optional "api_actor"`

          default: api_actor

        - `api_key_id: string`

        - `ip_address: string`

        - `user_agent: string`

      - `UserActor object`

        - `type: optional "user_actor"`

          default: user_actor

        - `email_address: string`

          format: email

        - `ip_address: string`

        - `user_agent: string`

        - `user_id: string`

      - `UnauthenticatedUserActor object`

        - `type: optional "unauthenticated_user_actor"`

          default: unauthenticated_user_actor

        - `ip_address: string`

        - `user_agent: string`

        - `unauthenticated_email_address: optional string or null`

          format: email

      - `AnthropicActor object`

        - `type: optional "anthropic_actor"`

          default: anthropic_actor

        - `email_address: optional string or null`

          format: email

      - `SystemActor object`

        Automated background processing performed by Anthropic systems, acting
        without a user or customer credential.

        - `type: optional "system_actor"`

          default: system_actor

        - `service: optional string or null`

          Name of the automated process that performed the action, when known.

      - `AgentActor object`

        An agent acting under its own identity rather than a user's.

        - `type: optional "agent_actor"`

          default: agent_actor

        - `agent_id: string`

          The agent's ID, such as "cagt_01HX...".

      - `AdminAPIKeyActor object`

        - `type: optional "admin_api_key_actor"`

          default: admin_api_key_actor

        - `admin_api_key_id: string`

        - `ip_address: string`

        - `user_agent: string`

      - `ServiceAccountActor object`

        - `type: optional "service_account_actor"`

          default: service_account_actor

        - `ip_address: string`

        - `service_account_id: string`

        - `user_agent: string`

      - `ScimDirectorySyncActor object`

        - `type: optional "scim_directory_sync_actor"`

          default: scim_directory_sync_actor

        - `directory_id: string`

        - `workos_event_id: string`

        - `idp_connection_type: optional string or null`

      - `FederatedIdentityActor object`

        A federated external workload authenticated via a verified OIDC token.

        Carries the verified issuer, subject, and audience claims from the
        presented JWT.

        - `type: optional "federated_identity_actor"`

          default: federated_identity_actor

        - `issuer: string`

        - `subject: string`

        - `audience: optional array of string`

        - `ip_address: optional string or null`

        - `user_agent: optional string or null`

      - `FederatedActor object`

        An external identity asserted by a trusted provider — a cloud-provider
        gateway or a customer-registered federation issuer — acting without an
        Anthropic-provisioned account or service account.

        - `type: optional "federated_actor"`

          default: federated_actor

        - `provider: Aws or Azure or Gcp or Oidc`

          - `Aws object`

            Asserting party: the AWS account the organization is bound to.

            - `type: optional "aws"`

              default: aws

            - `account_id: string`

            - `signed_principal: string`

              The AWS-signed ARN of the IAM principal that requested the token.

          - `Azure object`

            Asserting party: the Azure subscription the organization is bound to.

            - `type: optional "azure"`

              default: azure

            - `subscription_id: string`

          - `Gcp object`

            Asserting party: the GCP project the organization is bound to.

            - `type: optional "gcp"`

              default: gcp

            - `project_number: string`

          - `Oidc object`

            Asserting party: a customer-registered OIDC federation issuer.

            - `type: optional "oidc"`

              default: oidc

            - `issuer: optional string or null`

              The federation issuer's URL. Null when the presented credential failed verification.

        - `ip_address: optional string or null`

        - `subject: optional string or null`

          The provider's verified identifier for the caller; its form depends on the provider.

        - `user_agent: optional string or null`

      - `AttestedDeviceActor object`

        An attested mobile device authenticated via Apple App Attest.

        - `type: optional "attested_device_actor"`

          default: attested_device_actor

        - `external_client_id: string`

        - `kid_hash: string`

        - `ip_address: optional string or null`

        - `user_agent: optional string or null`

    - `id: optional string`

      Unique identifier for the activity e.g. 'activity_abcd1234'

    - `created_at: optional string`

      When this activity occurred.

      format: date-time

    - `new_plan: optional string or null`

      New plan type after upgrade.

    - `old_plan: optional string or null`

      Previous plan type.

    - `organization_id: optional string or null`

      Organization ID this activity is associated with

    - `organization_uuid: optional string or null`

      Organization UUID where the activity occurred. Null when the activity is not tied to an organization (for example, login and logout events or calls to the Compliance API).

  - `TrustedDeviceCredentialRotated object`

    The identity-verification credential of a trusted device was rotated to a new key.

    - `type: optional "trusted_device_credential_rotated"`

      default: trusted_device_credential_rotated

    - `actor: APIActor or UserActor or UnauthenticatedUserActor or 9 more`

      - `APIActor object`

        - `type: optional "api_actor"`

          default: api_actor

        - `api_key_id: string`

        - `ip_address: string`

        - `user_agent: string`

      - `UserActor object`

        - `type: optional "user_actor"`

          default: user_actor

        - `email_address: string`

          format: email

        - `ip_address: string`

        - `user_agent: string`

        - `user_id: string`

      - `UnauthenticatedUserActor object`

        - `type: optional "unauthenticated_user_actor"`

          default: unauthenticated_user_actor

        - `ip_address: string`

        - `user_agent: string`

        - `unauthenticated_email_address: optional string or null`

          format: email

      - `AnthropicActor object`

        - `type: optional "anthropic_actor"`

          default: anthropic_actor

        - `email_address: optional string or null`

          format: email

      - `SystemActor object`

        Automated background processing performed by Anthropic systems, acting
        without a user or customer credential.

        - `type: optional "system_actor"`

          default: system_actor

        - `service: optional string or null`

          Name of the automated process that performed the action, when known.

      - `AgentActor object`

        An agent acting under its own identity rather than a user's.

        - `type: optional "agent_actor"`

          default: agent_actor

        - `agent_id: string`

          The agent's ID, such as "cagt_01HX...".

      - `AdminAPIKeyActor object`

        - `type: optional "admin_api_key_actor"`

          default: admin_api_key_actor

        - `admin_api_key_id: string`

        - `ip_address: string`

        - `user_agent: string`

      - `ServiceAccountActor object`

        - `type: optional "service_account_actor"`

          default: service_account_actor

        - `ip_address: string`

        - `service_account_id: string`

        - `user_agent: string`

      - `ScimDirectorySyncActor object`

        - `type: optional "scim_directory_sync_actor"`

          default: scim_directory_sync_actor

        - `directory_id: string`

        - `workos_event_id: string`

        - `idp_connection_type: optional string or null`

      - `FederatedIdentityActor object`

        A federated external workload authenticated via a verified OIDC token.

        Carries the verified issuer, subject, and audience claims from the
        presented JWT.

        - `type: optional "federated_identity_actor"`

          default: federated_identity_actor

        - `issuer: string`

        - `subject: string`

        - `audience: optional array of string`

        - `ip_address: optional string or null`

        - `user_agent: optional string or null`

      - `FederatedActor object`

        An external identity asserted by a trusted provider — a cloud-provider
        gateway or a customer-registered federation issuer — acting without an
        Anthropic-provisioned account or service account.

        - `type: optional "federated_actor"`

          default: federated_actor

        - `provider: Aws or Azure or Gcp or Oidc`

          - `Aws object`

            Asserting party: the AWS account the organization is bound to.

            - `type: optional "aws"`

              default: aws

            - `account_id: string`

            - `signed_principal: string`

              The AWS-signed ARN of the IAM principal that requested the token.

          - `Azure object`

            Asserting party: the Azure subscription the organization is bound to.

            - `type: optional "azure"`

              default: azure

            - `subscription_id: string`

          - `Gcp object`

            Asserting party: the GCP project the organization is bound to.

            - `type: optional "gcp"`

              default: gcp

            - `project_number: string`

          - `Oidc object`

            Asserting party: a customer-registered OIDC federation issuer.

            - `type: optional "oidc"`

              default: oidc

            - `issuer: optional string or null`

              The federation issuer's URL. Null when the presented credential failed verification.

        - `ip_address: optional string or null`

        - `subject: optional string or null`

          The provider's verified identifier for the caller; its form depends on the provider.

        - `user_agent: optional string or null`

      - `AttestedDeviceActor object`

        An attested mobile device authenticated via Apple App Attest.

        - `type: optional "attested_device_actor"`

          default: attested_device_actor

        - `external_client_id: string`

        - `kid_hash: string`

        - `ip_address: optional string or null`

        - `user_agent: optional string or null`

    - `trusted_device_id: string`

      Identifier of the device whose credential was rotated, e.g. "tdev_...".

    - `id: optional string`

      Unique identifier for the activity e.g. 'activity_abcd1234'

    - `created_at: optional string`

      When this activity occurred.

      format: date-time

    - `organization_id: optional string or null`

      Organization ID this activity is associated with

    - `organization_uuid: optional string or null`

      Organization UUID where the activity occurred. Null when the activity is not tied to an organization (for example, login and logout events or calls to the Compliance API).

  - `TrustedDeviceEnrolled object`

    A device was enrolled as a trusted device for the user's account. Trusted devices can be used to confirm the user's identity for sensitive actions.

    - `type: optional "trusted_device_enrolled"`

      default: trusted_device_enrolled

    - `actor: APIActor or UserActor or UnauthenticatedUserActor or 9 more`

      - `APIActor object`

        - `type: optional "api_actor"`

          default: api_actor

        - `api_key_id: string`

        - `ip_address: string`

        - `user_agent: string`

      - `UserActor object`

        - `type: optional "user_actor"`

          default: user_actor

        - `email_address: string`

          format: email

        - `ip_address: string`

        - `user_agent: string`

        - `user_id: string`

      - `UnauthenticatedUserActor object`

        - `type: optional "unauthenticated_user_actor"`

          default: unauthenticated_user_actor

        - `ip_address: string`

        - `user_agent: string`

        - `unauthenticated_email_address: optional string or null`

          format: email

      - `AnthropicActor object`

        - `type: optional "anthropic_actor"`

          default: anthropic_actor

        - `email_address: optional string or null`

          format: email

      - `SystemActor object`

        Automated background processing performed by Anthropic systems, acting
        without a user or customer credential.

        - `type: optional "system_actor"`

          default: system_actor

        - `service: optional string or null`

          Name of the automated process that performed the action, when known.

      - `AgentActor object`

        An agent acting under its own identity rather than a user's.

        - `type: optional "agent_actor"`

          default: agent_actor

        - `agent_id: string`

          The agent's ID, such as "cagt_01HX...".

      - `AdminAPIKeyActor object`

        - `type: optional "admin_api_key_actor"`

          default: admin_api_key_actor

        - `admin_api_key_id: string`

        - `ip_address: string`

        - `user_agent: string`

      - `ServiceAccountActor object`

        - `type: optional "service_account_actor"`

          default: service_account_actor

        - `ip_address: string`

        - `service_account_id: string`

        - `user_agent: string`

      - `ScimDirectorySyncActor object`

        - `type: optional "scim_directory_sync_actor"`

          default: scim_directory_sync_actor

        - `directory_id: string`

        - `workos_event_id: string`

        - `idp_connection_type: optional string or null`

      - `FederatedIdentityActor object`

        A federated external workload authenticated via a verified OIDC token.

        Carries the verified issuer, subject, and audience claims from the
        presented JWT.

        - `type: optional "federated_identity_actor"`

          default: federated_identity_actor

        - `issuer: string`

        - `subject: string`

        - `audience: optional array of string`

        - `ip_address: optional string or null`

        - `user_agent: optional string or null`

      - `FederatedActor object`

        An external identity asserted by a trusted provider — a cloud-provider
        gateway or a customer-registered federation issuer — acting without an
        Anthropic-provisioned account or service account.

        - `type: optional "federated_actor"`

          default: federated_actor

        - `provider: Aws or Azure or Gcp or Oidc`

          - `Aws object`

            Asserting party: the AWS account the organization is bound to.

            - `type: optional "aws"`

              default: aws

            - `account_id: string`

            - `signed_principal: string`

              The AWS-signed ARN of the IAM principal that requested the token.

          - `Azure object`

            Asserting party: the Azure subscription the organization is bound to.

            - `type: optional "azure"`

              default: azure

            - `subscription_id: string`

          - `Gcp object`

            Asserting party: the GCP project the organization is bound to.

            - `type: optional "gcp"`

              default: gcp

            - `project_number: string`

          - `Oidc object`

            Asserting party: a customer-registered OIDC federation issuer.

            - `type: optional "oidc"`

              default: oidc

            - `issuer: optional string or null`

              The federation issuer's URL. Null when the presented credential failed verification.

        - `ip_address: optional string or null`

        - `subject: optional string or null`

          The provider's verified identifier for the caller; its form depends on the provider.

        - `user_agent: optional string or null`

      - `AttestedDeviceActor object`

        An attested mobile device authenticated via Apple App Attest.

        - `type: optional "attested_device_actor"`

          default: attested_device_actor

        - `external_client_id: string`

        - `kid_hash: string`

        - `ip_address: optional string or null`

        - `user_agent: optional string or null`

    - `enrollment_method: "oauth" or "session" or "unspecified"`

      How the user confirmed their identity when enrolling the device.

      - `"oauth"`

      - `"session"`

      - `"unspecified"`

    - `platform: "android" or "claude_in_slack" or "desktop_app" or 4 more`

      The kind of client the enrollment request came from.

      - `"android"`

      - `"claude_in_slack"`

      - `"desktop_app"`

      - `"ios"`

      - `"unspecified"`

      - `"web_claude_ai"`

      - `"web_console"`

    - `trusted_device_id: string`

      Identifier of the device that was enrolled, e.g. "tdev_...".

    - `id: optional string`

      Unique identifier for the activity e.g. 'activity_abcd1234'

    - `created_at: optional string`

      When this activity occurred.

      format: date-time

    - `organization_id: optional string or null`

      Organization ID this activity is associated with

    - `organization_uuid: optional string or null`

      Organization UUID where the activity occurred. Null when the activity is not tied to an organization (for example, login and logout events or calls to the Compliance API).

  - `TrustedDeviceRevoked object`

    A trusted device was removed from the user's account.

    - `type: optional "trusted_device_revoked"`

      default: trusted_device_revoked

    - `actor: APIActor or UserActor or UnauthenticatedUserActor or 9 more`

      - `APIActor object`

        - `type: optional "api_actor"`

          default: api_actor

        - `api_key_id: string`

        - `ip_address: string`

        - `user_agent: string`

      - `UserActor object`

        - `type: optional "user_actor"`

          default: user_actor

        - `email_address: string`

          format: email

        - `ip_address: string`

        - `user_agent: string`

        - `user_id: string`

      - `UnauthenticatedUserActor object`

        - `type: optional "unauthenticated_user_actor"`

          default: unauthenticated_user_actor

        - `ip_address: string`

        - `user_agent: string`

        - `unauthenticated_email_address: optional string or null`

          format: email

      - `AnthropicActor object`

        - `type: optional "anthropic_actor"`

          default: anthropic_actor

        - `email_address: optional string or null`

          format: email

      - `SystemActor object`

        Automated background processing performed by Anthropic systems, acting
        without a user or customer credential.

        - `type: optional "system_actor"`

          default: system_actor

        - `service: optional string or null`

          Name of the automated process that performed the action, when known.

      - `AgentActor object`

        An agent acting under its own identity rather than a user's.

        - `type: optional "agent_actor"`

          default: agent_actor

        - `agent_id: string`

          The agent's ID, such as "cagt_01HX...".

      - `AdminAPIKeyActor object`

        - `type: optional "admin_api_key_actor"`

          default: admin_api_key_actor

        - `admin_api_key_id: string`

        - `ip_address: string`

        - `user_agent: string`

      - `ServiceAccountActor object`

        - `type: optional "service_account_actor"`

          default: service_account_actor

        - `ip_address: string`

        - `service_account_id: string`

        - `user_agent: string`

      - `ScimDirectorySyncActor object`

        - `type: optional "scim_directory_sync_actor"`

          default: scim_directory_sync_actor

        - `directory_id: string`

        - `workos_event_id: string`

        - `idp_connection_type: optional string or null`

      - `FederatedIdentityActor object`

        A federated external workload authenticated via a verified OIDC token.

        Carries the verified issuer, subject, and audience claims from the
        presented JWT.

        - `type: optional "federated_identity_actor"`

          default: federated_identity_actor

        - `issuer: string`

        - `subject: string`

        - `audience: optional array of string`

        - `ip_address: optional string or null`

        - `user_agent: optional string or null`

      - `FederatedActor object`

        An external identity asserted by a trusted provider — a cloud-provider
        gateway or a customer-registered federation issuer — acting without an
        Anthropic-provisioned account or service account.

        - `type: optional "federated_actor"`

          default: federated_actor

        - `provider: Aws or Azure or Gcp or Oidc`

          - `Aws object`

            Asserting party: the AWS account the organization is bound to.

            - `type: optional "aws"`

              default: aws

            - `account_id: string`

            - `signed_principal: string`

              The AWS-signed ARN of the IAM principal that requested the token.

          - `Azure object`

            Asserting party: the Azure subscription the organization is bound to.

            - `type: optional "azure"`

              default: azure

            - `subscription_id: string`

          - `Gcp object`

            Asserting party: the GCP project the organization is bound to.

            - `type: optional "gcp"`

              default: gcp

            - `project_number: string`

          - `Oidc object`

            Asserting party: a customer-registered OIDC federation issuer.

            - `type: optional "oidc"`

              default: oidc

            - `issuer: optional string or null`

              The federation issuer's URL. Null when the presented credential failed verification.

        - `ip_address: optional string or null`

        - `subject: optional string or null`

          The provider's verified identifier for the caller; its form depends on the provider.

        - `user_agent: optional string or null`

      - `AttestedDeviceActor object`

        An attested mobile device authenticated via Apple App Attest.

        - `type: optional "attested_device_actor"`

          default: attested_device_actor

        - `external_client_id: string`

        - `kid_hash: string`

        - `ip_address: optional string or null`

        - `user_agent: optional string or null`

    - `reason: "org_member_removed" or "superseded" or "unspecified" or "user_revoked"`

      Why the device trust was removed.

      - `"org_member_removed"`

      - `"superseded"`

      - `"unspecified"`

      - `"user_revoked"`

    - `id: optional string`

      Unique identifier for the activity e.g. 'activity_abcd1234'

    - `created_at: optional string`

      When this activity occurred.

      format: date-time

    - `organization_id: optional string or null`

      Organization ID this activity is associated with

    - `organization_uuid: optional string or null`

      Organization UUID where the activity occurred. Null when the activity is not tied to an organization (for example, login and logout events or calls to the Compliance API).

    - `revoked_count: optional number or null`

      Number of devices removed. Set when a security action removed all of the user's trusted devices at once; absent when a single device was removed (see trusted_device_id).

    - `trusted_device_id: optional string or null`

      Identifier of the device that was removed, e.g. "tdev_...". Set when a single device was removed; absent when several devices were removed at once (see revoked_count).

  - `TunnelArchived object`

    An MCP tunnel was archived.

    - `type: optional "tunnel_archived"`

      default: tunnel_archived

    - `actor: APIActor or UserActor or UnauthenticatedUserActor or 9 more`

      - `APIActor object`

        - `type: optional "api_actor"`

          default: api_actor

        - `api_key_id: string`

        - `ip_address: string`

        - `user_agent: string`

      - `UserActor object`

        - `type: optional "user_actor"`

          default: user_actor

        - `email_address: string`

          format: email

        - `ip_address: string`

        - `user_agent: string`

        - `user_id: string`

      - `UnauthenticatedUserActor object`

        - `type: optional "unauthenticated_user_actor"`

          default: unauthenticated_user_actor

        - `ip_address: string`

        - `user_agent: string`

        - `unauthenticated_email_address: optional string or null`

          format: email

      - `AnthropicActor object`

        - `type: optional "anthropic_actor"`

          default: anthropic_actor

        - `email_address: optional string or null`

          format: email

      - `SystemActor object`

        Automated background processing performed by Anthropic systems, acting
        without a user or customer credential.

        - `type: optional "system_actor"`

          default: system_actor

        - `service: optional string or null`

          Name of the automated process that performed the action, when known.

      - `AgentActor object`

        An agent acting under its own identity rather than a user's.

        - `type: optional "agent_actor"`

          default: agent_actor

        - `agent_id: string`

          The agent's ID, such as "cagt_01HX...".

      - `AdminAPIKeyActor object`

        - `type: optional "admin_api_key_actor"`

          default: admin_api_key_actor

        - `admin_api_key_id: string`

        - `ip_address: string`

        - `user_agent: string`

      - `ServiceAccountActor object`

        - `type: optional "service_account_actor"`

          default: service_account_actor

        - `ip_address: string`

        - `service_account_id: string`

        - `user_agent: string`

      - `ScimDirectorySyncActor object`

        - `type: optional "scim_directory_sync_actor"`

          default: scim_directory_sync_actor

        - `directory_id: string`

        - `workos_event_id: string`

        - `idp_connection_type: optional string or null`

      - `FederatedIdentityActor object`

        A federated external workload authenticated via a verified OIDC token.

        Carries the verified issuer, subject, and audience claims from the
        presented JWT.

        - `type: optional "federated_identity_actor"`

          default: federated_identity_actor

        - `issuer: string`

        - `subject: string`

        - `audience: optional array of string`

        - `ip_address: optional string or null`

        - `user_agent: optional string or null`

      - `FederatedActor object`

        An external identity asserted by a trusted provider — a cloud-provider
        gateway or a customer-registered federation issuer — acting without an
        Anthropic-provisioned account or service account.

        - `type: optional "federated_actor"`

          default: federated_actor

        - `provider: Aws or Azure or Gcp or Oidc`

          - `Aws object`

            Asserting party: the AWS account the organization is bound to.

            - `type: optional "aws"`

              default: aws

            - `account_id: string`

            - `signed_principal: string`

              The AWS-signed ARN of the IAM principal that requested the token.

          - `Azure object`

            Asserting party: the Azure subscription the organization is bound to.

            - `type: optional "azure"`

              default: azure

            - `subscription_id: string`

          - `Gcp object`

            Asserting party: the GCP project the organization is bound to.

            - `type: optional "gcp"`

              default: gcp

            - `project_number: string`

          - `Oidc object`

            Asserting party: a customer-registered OIDC federation issuer.

            - `type: optional "oidc"`

              default: oidc

            - `issuer: optional string or null`

              The federation issuer's URL. Null when the presented credential failed verification.

        - `ip_address: optional string or null`

        - `subject: optional string or null`

          The provider's verified identifier for the caller; its form depends on the provider.

        - `user_agent: optional string or null`

      - `AttestedDeviceActor object`

        An attested mobile device authenticated via Apple App Attest.

        - `type: optional "attested_device_actor"`

          default: attested_device_actor

        - `external_client_id: string`

        - `kid_hash: string`

        - `ip_address: optional string or null`

        - `user_agent: optional string or null`

    - `tunnel_id: string`

    - `id: optional string`

      Unique identifier for the activity e.g. 'activity_abcd1234'

    - `created_at: optional string`

      When this activity occurred.

      format: date-time

    - `organization_id: optional string or null`

      Organization ID this activity is associated with

    - `organization_uuid: optional string or null`

      Organization UUID where the activity occurred. Null when the activity is not tied to an organization (for example, login and logout events or calls to the Compliance API).

  - `TunnelCertificateAdded object`

    An inner-TLS CA certificate was added to a tunnel.

    - `type: optional "tunnel_certificate_added"`

      default: tunnel_certificate_added

    - `actor: APIActor or UserActor or UnauthenticatedUserActor or 9 more`

      - `APIActor object`

        - `type: optional "api_actor"`

          default: api_actor

        - `api_key_id: string`

        - `ip_address: string`

        - `user_agent: string`

      - `UserActor object`

        - `type: optional "user_actor"`

          default: user_actor

        - `email_address: string`

          format: email

        - `ip_address: string`

        - `user_agent: string`

        - `user_id: string`

      - `UnauthenticatedUserActor object`

        - `type: optional "unauthenticated_user_actor"`

          default: unauthenticated_user_actor

        - `ip_address: string`

        - `user_agent: string`

        - `unauthenticated_email_address: optional string or null`

          format: email

      - `AnthropicActor object`

        - `type: optional "anthropic_actor"`

          default: anthropic_actor

        - `email_address: optional string or null`

          format: email

      - `SystemActor object`

        Automated background processing performed by Anthropic systems, acting
        without a user or customer credential.

        - `type: optional "system_actor"`

          default: system_actor

        - `service: optional string or null`

          Name of the automated process that performed the action, when known.

      - `AgentActor object`

        An agent acting under its own identity rather than a user's.

        - `type: optional "agent_actor"`

          default: agent_actor

        - `agent_id: string`

          The agent's ID, such as "cagt_01HX...".

      - `AdminAPIKeyActor object`

        - `type: optional "admin_api_key_actor"`

          default: admin_api_key_actor

        - `admin_api_key_id: string`

        - `ip_address: string`

        - `user_agent: string`

      - `ServiceAccountActor object`

        - `type: optional "service_account_actor"`

          default: service_account_actor

        - `ip_address: string`

        - `service_account_id: string`

        - `user_agent: string`

      - `ScimDirectorySyncActor object`

        - `type: optional "scim_directory_sync_actor"`

          default: scim_directory_sync_actor

        - `directory_id: string`

        - `workos_event_id: string`

        - `idp_connection_type: optional string or null`

      - `FederatedIdentityActor object`

        A federated external workload authenticated via a verified OIDC token.

        Carries the verified issuer, subject, and audience claims from the
        presented JWT.

        - `type: optional "federated_identity_actor"`

          default: federated_identity_actor

        - `issuer: string`

        - `subject: string`

        - `audience: optional array of string`

        - `ip_address: optional string or null`

        - `user_agent: optional string or null`

      - `FederatedActor object`

        An external identity asserted by a trusted provider — a cloud-provider
        gateway or a customer-registered federation issuer — acting without an
        Anthropic-provisioned account or service account.

        - `type: optional "federated_actor"`

          default: federated_actor

        - `provider: Aws or Azure or Gcp or Oidc`

          - `Aws object`

            Asserting party: the AWS account the organization is bound to.

            - `type: optional "aws"`

              default: aws

            - `account_id: string`

            - `signed_principal: string`

              The AWS-signed ARN of the IAM principal that requested the token.

          - `Azure object`

            Asserting party: the Azure subscription the organization is bound to.

            - `type: optional "azure"`

              default: azure

            - `subscription_id: string`

          - `Gcp object`

            Asserting party: the GCP project the organization is bound to.

            - `type: optional "gcp"`

              default: gcp

            - `project_number: string`

          - `Oidc object`

            Asserting party: a customer-registered OIDC federation issuer.

            - `type: optional "oidc"`

              default: oidc

            - `issuer: optional string or null`

              The federation issuer's URL. Null when the presented credential failed verification.

        - `ip_address: optional string or null`

        - `subject: optional string or null`

          The provider's verified identifier for the caller; its form depends on the provider.

        - `user_agent: optional string or null`

      - `AttestedDeviceActor object`

        An attested mobile device authenticated via Apple App Attest.

        - `type: optional "attested_device_actor"`

          default: attested_device_actor

        - `external_client_id: string`

        - `kid_hash: string`

        - `ip_address: optional string or null`

        - `user_agent: optional string or null`

    - `certificate_id: string`

    - `tunnel_id: string`

    - `id: optional string`

      Unique identifier for the activity e.g. 'activity_abcd1234'

    - `certificate_fingerprint: optional string or null`

    - `created_at: optional string`

      When this activity occurred.

      format: date-time

    - `organization_id: optional string or null`

      Organization ID this activity is associated with

    - `organization_uuid: optional string or null`

      Organization UUID where the activity occurred. Null when the activity is not tied to an organization (for example, login and logout events or calls to the Compliance API).

  - `TunnelCertificateRevoked object`

    An inner-TLS CA certificate was revoked from a tunnel.

    - `type: optional "tunnel_certificate_revoked"`

      default: tunnel_certificate_revoked

    - `actor: APIActor or UserActor or UnauthenticatedUserActor or 9 more`

      - `APIActor object`

        - `type: optional "api_actor"`

          default: api_actor

        - `api_key_id: string`

        - `ip_address: string`

        - `user_agent: string`

      - `UserActor object`

        - `type: optional "user_actor"`

          default: user_actor

        - `email_address: string`

          format: email

        - `ip_address: string`

        - `user_agent: string`

        - `user_id: string`

      - `UnauthenticatedUserActor object`

        - `type: optional "unauthenticated_user_actor"`

          default: unauthenticated_user_actor

        - `ip_address: string`

        - `user_agent: string`

        - `unauthenticated_email_address: optional string or null`

          format: email

      - `AnthropicActor object`

        - `type: optional "anthropic_actor"`

          default: anthropic_actor

        - `email_address: optional string or null`

          format: email

      - `SystemActor object`

        Automated background processing performed by Anthropic systems, acting
        without a user or customer credential.

        - `type: optional "system_actor"`

          default: system_actor

        - `service: optional string or null`

          Name of the automated process that performed the action, when known.

      - `AgentActor object`

        An agent acting under its own identity rather than a user's.

        - `type: optional "agent_actor"`

          default: agent_actor

        - `agent_id: string`

          The agent's ID, such as "cagt_01HX...".

      - `AdminAPIKeyActor object`

        - `type: optional "admin_api_key_actor"`

          default: admin_api_key_actor

        - `admin_api_key_id: string`

        - `ip_address: string`

        - `user_agent: string`

      - `ServiceAccountActor object`

        - `type: optional "service_account_actor"`

          default: service_account_actor

        - `ip_address: string`

        - `service_account_id: string`

        - `user_agent: string`

      - `ScimDirectorySyncActor object`

        - `type: optional "scim_directory_sync_actor"`

          default: scim_directory_sync_actor

        - `directory_id: string`

        - `workos_event_id: string`

        - `idp_connection_type: optional string or null`

      - `FederatedIdentityActor object`

        A federated external workload authenticated via a verified OIDC token.

        Carries the verified issuer, subject, and audience claims from the
        presented JWT.

        - `type: optional "federated_identity_actor"`

          default: federated_identity_actor

        - `issuer: string`

        - `subject: string`

        - `audience: optional array of string`

        - `ip_address: optional string or null`

        - `user_agent: optional string or null`

      - `FederatedActor object`

        An external identity asserted by a trusted provider — a cloud-provider
        gateway or a customer-registered federation issuer — acting without an
        Anthropic-provisioned account or service account.

        - `type: optional "federated_actor"`

          default: federated_actor

        - `provider: Aws or Azure or Gcp or Oidc`

          - `Aws object`

            Asserting party: the AWS account the organization is bound to.

            - `type: optional "aws"`

              default: aws

            - `account_id: string`

            - `signed_principal: string`

              The AWS-signed ARN of the IAM principal that requested the token.

          - `Azure object`

            Asserting party: the Azure subscription the organization is bound to.

            - `type: optional "azure"`

              default: azure

            - `subscription_id: string`

          - `Gcp object`

            Asserting party: the GCP project the organization is bound to.

            - `type: optional "gcp"`

              default: gcp

            - `project_number: string`

          - `Oidc object`

            Asserting party: a customer-registered OIDC federation issuer.

            - `type: optional "oidc"`

              default: oidc

            - `issuer: optional string or null`

              The federation issuer's URL. Null when the presented credential failed verification.

        - `ip_address: optional string or null`

        - `subject: optional string or null`

          The provider's verified identifier for the caller; its form depends on the provider.

        - `user_agent: optional string or null`

      - `AttestedDeviceActor object`

        An attested mobile device authenticated via Apple App Attest.

        - `type: optional "attested_device_actor"`

          default: attested_device_actor

        - `external_client_id: string`

        - `kid_hash: string`

        - `ip_address: optional string or null`

        - `user_agent: optional string or null`

    - `certificate_id: string`

    - `tunnel_id: string`

    - `id: optional string`

      Unique identifier for the activity e.g. 'activity_abcd1234'

    - `certificate_fingerprint: optional string or null`

    - `created_at: optional string`

      When this activity occurred.

      format: date-time

    - `organization_id: optional string or null`

      Organization ID this activity is associated with

    - `organization_uuid: optional string or null`

      Organization UUID where the activity occurred. Null when the activity is not tied to an organization (for example, login and logout events or calls to the Compliance API).

  - `TunnelCreated object`

    An MCP tunnel was created.

    - `type: optional "tunnel_created"`

      default: tunnel_created

    - `actor: APIActor or UserActor or UnauthenticatedUserActor or 9 more`

      - `APIActor object`

        - `type: optional "api_actor"`

          default: api_actor

        - `api_key_id: string`

        - `ip_address: string`

        - `user_agent: string`

      - `UserActor object`

        - `type: optional "user_actor"`

          default: user_actor

        - `email_address: string`

          format: email

        - `ip_address: string`

        - `user_agent: string`

        - `user_id: string`

      - `UnauthenticatedUserActor object`

        - `type: optional "unauthenticated_user_actor"`

          default: unauthenticated_user_actor

        - `ip_address: string`

        - `user_agent: string`

        - `unauthenticated_email_address: optional string or null`

          format: email

      - `AnthropicActor object`

        - `type: optional "anthropic_actor"`

          default: anthropic_actor

        - `email_address: optional string or null`

          format: email

      - `SystemActor object`

        Automated background processing performed by Anthropic systems, acting
        without a user or customer credential.

        - `type: optional "system_actor"`

          default: system_actor

        - `service: optional string or null`

          Name of the automated process that performed the action, when known.

      - `AgentActor object`

        An agent acting under its own identity rather than a user's.

        - `type: optional "agent_actor"`

          default: agent_actor

        - `agent_id: string`

          The agent's ID, such as "cagt_01HX...".

      - `AdminAPIKeyActor object`

        - `type: optional "admin_api_key_actor"`

          default: admin_api_key_actor

        - `admin_api_key_id: string`

        - `ip_address: string`

        - `user_agent: string`

      - `ServiceAccountActor object`

        - `type: optional "service_account_actor"`

          default: service_account_actor

        - `ip_address: string`

        - `service_account_id: string`

        - `user_agent: string`

      - `ScimDirectorySyncActor object`

        - `type: optional "scim_directory_sync_actor"`

          default: scim_directory_sync_actor

        - `directory_id: string`

        - `workos_event_id: string`

        - `idp_connection_type: optional string or null`

      - `FederatedIdentityActor object`

        A federated external workload authenticated via a verified OIDC token.

        Carries the verified issuer, subject, and audience claims from the
        presented JWT.

        - `type: optional "federated_identity_actor"`

          default: federated_identity_actor

        - `issuer: string`

        - `subject: string`

        - `audience: optional array of string`

        - `ip_address: optional string or null`

        - `user_agent: optional string or null`

      - `FederatedActor object`

        An external identity asserted by a trusted provider — a cloud-provider
        gateway or a customer-registered federation issuer — acting without an
        Anthropic-provisioned account or service account.

        - `type: optional "federated_actor"`

          default: federated_actor

        - `provider: Aws or Azure or Gcp or Oidc`

          - `Aws object`

            Asserting party: the AWS account the organization is bound to.

            - `type: optional "aws"`

              default: aws

            - `account_id: string`

            - `signed_principal: string`

              The AWS-signed ARN of the IAM principal that requested the token.

          - `Azure object`

            Asserting party: the Azure subscription the organization is bound to.

            - `type: optional "azure"`

              default: azure

            - `subscription_id: string`

          - `Gcp object`

            Asserting party: the GCP project the organization is bound to.

            - `type: optional "gcp"`

              default: gcp

            - `project_number: string`

          - `Oidc object`

            Asserting party: a customer-registered OIDC federation issuer.

            - `type: optional "oidc"`

              default: oidc

            - `issuer: optional string or null`

              The federation issuer's URL. Null when the presented credential failed verification.

        - `ip_address: optional string or null`

        - `subject: optional string or null`

          The provider's verified identifier for the caller; its form depends on the provider.

        - `user_agent: optional string or null`

      - `AttestedDeviceActor object`

        An attested mobile device authenticated via Apple App Attest.

        - `type: optional "attested_device_actor"`

          default: attested_device_actor

        - `external_client_id: string`

        - `kid_hash: string`

        - `ip_address: optional string or null`

        - `user_agent: optional string or null`

    - `tunnel_id: string`

    - `id: optional string`

      Unique identifier for the activity e.g. 'activity_abcd1234'

    - `created_at: optional string`

      When this activity occurred.

      format: date-time

    - `organization_id: optional string or null`

      Organization ID this activity is associated with

    - `organization_uuid: optional string or null`

      Organization UUID where the activity occurred. Null when the activity is not tied to an organization (for example, login and logout events or calls to the Compliance API).

    - `tunnel_token_id: optional string or null`

      Id of the tunnel token issued with the tunnel and returned once in the create response; set only when creating the tunnel also issued its token, and absent for a tunnel whose token is revealed separately

  - `TunnelTokenMinted object`

    An access token for MCP tunnels was created.

    - `type: optional "tunnel_token_minted"`

      default: tunnel_token_minted

    - `actor: APIActor or UserActor or UnauthenticatedUserActor or 9 more`

      - `APIActor object`

        - `type: optional "api_actor"`

          default: api_actor

        - `api_key_id: string`

        - `ip_address: string`

        - `user_agent: string`

      - `UserActor object`

        - `type: optional "user_actor"`

          default: user_actor

        - `email_address: string`

          format: email

        - `ip_address: string`

        - `user_agent: string`

        - `user_id: string`

      - `UnauthenticatedUserActor object`

        - `type: optional "unauthenticated_user_actor"`

          default: unauthenticated_user_actor

        - `ip_address: string`

        - `user_agent: string`

        - `unauthenticated_email_address: optional string or null`

          format: email

      - `AnthropicActor object`

        - `type: optional "anthropic_actor"`

          default: anthropic_actor

        - `email_address: optional string or null`

          format: email

      - `SystemActor object`

        Automated background processing performed by Anthropic systems, acting
        without a user or customer credential.

        - `type: optional "system_actor"`

          default: system_actor

        - `service: optional string or null`

          Name of the automated process that performed the action, when known.

      - `AgentActor object`

        An agent acting under its own identity rather than a user's.

        - `type: optional "agent_actor"`

          default: agent_actor

        - `agent_id: string`

          The agent's ID, such as "cagt_01HX...".

      - `AdminAPIKeyActor object`

        - `type: optional "admin_api_key_actor"`

          default: admin_api_key_actor

        - `admin_api_key_id: string`

        - `ip_address: string`

        - `user_agent: string`

      - `ServiceAccountActor object`

        - `type: optional "service_account_actor"`

          default: service_account_actor

        - `ip_address: string`

        - `service_account_id: string`

        - `user_agent: string`

      - `ScimDirectorySyncActor object`

        - `type: optional "scim_directory_sync_actor"`

          default: scim_directory_sync_actor

        - `directory_id: string`

        - `workos_event_id: string`

        - `idp_connection_type: optional string or null`

      - `FederatedIdentityActor object`

        A federated external workload authenticated via a verified OIDC token.

        Carries the verified issuer, subject, and audience claims from the
        presented JWT.

        - `type: optional "federated_identity_actor"`

          default: federated_identity_actor

        - `issuer: string`

        - `subject: string`

        - `audience: optional array of string`

        - `ip_address: optional string or null`

        - `user_agent: optional string or null`

      - `FederatedActor object`

        An external identity asserted by a trusted provider — a cloud-provider
        gateway or a customer-registered federation issuer — acting without an
        Anthropic-provisioned account or service account.

        - `type: optional "federated_actor"`

          default: federated_actor

        - `provider: Aws or Azure or Gcp or Oidc`

          - `Aws object`

            Asserting party: the AWS account the organization is bound to.

            - `type: optional "aws"`

              default: aws

            - `account_id: string`

            - `signed_principal: string`

              The AWS-signed ARN of the IAM principal that requested the token.

          - `Azure object`

            Asserting party: the Azure subscription the organization is bound to.

            - `type: optional "azure"`

              default: azure

            - `subscription_id: string`

          - `Gcp object`

            Asserting party: the GCP project the organization is bound to.

            - `type: optional "gcp"`

              default: gcp

            - `project_number: string`

          - `Oidc object`

            Asserting party: a customer-registered OIDC federation issuer.

            - `type: optional "oidc"`

              default: oidc

            - `issuer: optional string or null`

              The federation issuer's URL. Null when the presented credential failed verification.

        - `ip_address: optional string or null`

        - `subject: optional string or null`

          The provider's verified identifier for the caller; its form depends on the provider.

        - `user_agent: optional string or null`

      - `AttestedDeviceActor object`

        An attested mobile device authenticated via Apple App Attest.

        - `type: optional "attested_device_actor"`

          default: attested_device_actor

        - `external_client_id: string`

        - `kid_hash: string`

        - `ip_address: optional string or null`

        - `user_agent: optional string or null`

    - `token_id: string`

    - `id: optional string`

      Unique identifier for the activity e.g. 'activity_abcd1234'

    - `created_at: optional string`

      When this activity occurred.

      format: date-time

    - `organization_id: optional string or null`

      Organization ID this activity is associated with

    - `organization_uuid: optional string or null`

      Organization UUID where the activity occurred. Null when the activity is not tied to an organization (for example, login and logout events or calls to the Compliance API).

    - `token_name: optional string or null`

    - `tunnel_id: optional string or null`

      Id of the one tunnel that the token is limited to; absent for a token that is not limited to one tunnel

  - `TunnelTokenRevealed object`

    The Cloudflare connector secret for a tunnel was revealed to the caller.

    - `type: optional "tunnel_token_revealed"`

      default: tunnel_token_revealed

    - `actor: APIActor or UserActor or UnauthenticatedUserActor or 9 more`

      - `APIActor object`

        - `type: optional "api_actor"`

          default: api_actor

        - `api_key_id: string`

        - `ip_address: string`

        - `user_agent: string`

      - `UserActor object`

        - `type: optional "user_actor"`

          default: user_actor

        - `email_address: string`

          format: email

        - `ip_address: string`

        - `user_agent: string`

        - `user_id: string`

      - `UnauthenticatedUserActor object`

        - `type: optional "unauthenticated_user_actor"`

          default: unauthenticated_user_actor

        - `ip_address: string`

        - `user_agent: string`

        - `unauthenticated_email_address: optional string or null`

          format: email

      - `AnthropicActor object`

        - `type: optional "anthropic_actor"`

          default: anthropic_actor

        - `email_address: optional string or null`

          format: email

      - `SystemActor object`

        Automated background processing performed by Anthropic systems, acting
        without a user or customer credential.

        - `type: optional "system_actor"`

          default: system_actor

        - `service: optional string or null`

          Name of the automated process that performed the action, when known.

      - `AgentActor object`

        An agent acting under its own identity rather than a user's.

        - `type: optional "agent_actor"`

          default: agent_actor

        - `agent_id: string`

          The agent's ID, such as "cagt_01HX...".

      - `AdminAPIKeyActor object`

        - `type: optional "admin_api_key_actor"`

          default: admin_api_key_actor

        - `admin_api_key_id: string`

        - `ip_address: string`

        - `user_agent: string`

      - `ServiceAccountActor object`

        - `type: optional "service_account_actor"`

          default: service_account_actor

        - `ip_address: string`

        - `service_account_id: string`

        - `user_agent: string`

      - `ScimDirectorySyncActor object`

        - `type: optional "scim_directory_sync_actor"`

          default: scim_directory_sync_actor

        - `directory_id: string`

        - `workos_event_id: string`

        - `idp_connection_type: optional string or null`

      - `FederatedIdentityActor object`

        A federated external workload authenticated via a verified OIDC token.

        Carries the verified issuer, subject, and audience claims from the
        presented JWT.

        - `type: optional "federated_identity_actor"`

          default: federated_identity_actor

        - `issuer: string`

        - `subject: string`

        - `audience: optional array of string`

        - `ip_address: optional string or null`

        - `user_agent: optional string or null`

      - `FederatedActor object`

        An external identity asserted by a trusted provider — a cloud-provider
        gateway or a customer-registered federation issuer — acting without an
        Anthropic-provisioned account or service account.

        - `type: optional "federated_actor"`

          default: federated_actor

        - `provider: Aws or Azure or Gcp or Oidc`

          - `Aws object`

            Asserting party: the AWS account the organization is bound to.

            - `type: optional "aws"`

              default: aws

            - `account_id: string`

            - `signed_principal: string`

              The AWS-signed ARN of the IAM principal that requested the token.

          - `Azure object`

            Asserting party: the Azure subscription the organization is bound to.

            - `type: optional "azure"`

              default: azure

            - `subscription_id: string`

          - `Gcp object`

            Asserting party: the GCP project the organization is bound to.

            - `type: optional "gcp"`

              default: gcp

            - `project_number: string`

          - `Oidc object`

            Asserting party: a customer-registered OIDC federation issuer.

            - `type: optional "oidc"`

              default: oidc

            - `issuer: optional string or null`

              The federation issuer's URL. Null when the presented credential failed verification.

        - `ip_address: optional string or null`

        - `subject: optional string or null`

          The provider's verified identifier for the caller; its form depends on the provider.

        - `user_agent: optional string or null`

      - `AttestedDeviceActor object`

        An attested mobile device authenticated via Apple App Attest.

        - `type: optional "attested_device_actor"`

          default: attested_device_actor

        - `external_client_id: string`

        - `kid_hash: string`

        - `ip_address: optional string or null`

        - `user_agent: optional string or null`

    - `tunnel_id: string`

    - `tunnel_token_id: string`

    - `id: optional string`

      Unique identifier for the activity e.g. 'activity_abcd1234'

    - `created_at: optional string`

      When this activity occurred.

      format: date-time

    - `organization_id: optional string or null`

      Organization ID this activity is associated with

    - `organization_uuid: optional string or null`

      Organization UUID where the activity occurred. Null when the activity is not tied to an organization (for example, login and logout events or calls to the Compliance API).

  - `TunnelTokenRevoked object`

    An access token for MCP tunnels was revoked.

    - `type: optional "tunnel_token_revoked"`

      default: tunnel_token_revoked

    - `actor: APIActor or UserActor or UnauthenticatedUserActor or 9 more`

      - `APIActor object`

        - `type: optional "api_actor"`

          default: api_actor

        - `api_key_id: string`

        - `ip_address: string`

        - `user_agent: string`

      - `UserActor object`

        - `type: optional "user_actor"`

          default: user_actor

        - `email_address: string`

          format: email

        - `ip_address: string`

        - `user_agent: string`

        - `user_id: string`

      - `UnauthenticatedUserActor object`

        - `type: optional "unauthenticated_user_actor"`

          default: unauthenticated_user_actor

        - `ip_address: string`

        - `user_agent: string`

        - `unauthenticated_email_address: optional string or null`

          format: email

      - `AnthropicActor object`

        - `type: optional "anthropic_actor"`

          default: anthropic_actor

        - `email_address: optional string or null`

          format: email

      - `SystemActor object`

        Automated background processing performed by Anthropic systems, acting
        without a user or customer credential.

        - `type: optional "system_actor"`

          default: system_actor

        - `service: optional string or null`

          Name of the automated process that performed the action, when known.

      - `AgentActor object`

        An agent acting under its own identity rather than a user's.

        - `type: optional "agent_actor"`

          default: agent_actor

        - `agent_id: string`

          The agent's ID, such as "cagt_01HX...".

      - `AdminAPIKeyActor object`

        - `type: optional "admin_api_key_actor"`

          default: admin_api_key_actor

        - `admin_api_key_id: string`

        - `ip_address: string`

        - `user_agent: string`

      - `ServiceAccountActor object`

        - `type: optional "service_account_actor"`

          default: service_account_actor

        - `ip_address: string`

        - `service_account_id: string`

        - `user_agent: string`

      - `ScimDirectorySyncActor object`

        - `type: optional "scim_directory_sync_actor"`

          default: scim_directory_sync_actor

        - `directory_id: string`

        - `workos_event_id: string`

        - `idp_connection_type: optional string or null`

      - `FederatedIdentityActor object`

        A federated external workload authenticated via a verified OIDC token.

        Carries the verified issuer, subject, and audience claims from the
        presented JWT.

        - `type: optional "federated_identity_actor"`

          default: federated_identity_actor

        - `issuer: string`

        - `subject: string`

        - `audience: optional array of string`

        - `ip_address: optional string or null`

        - `user_agent: optional string or null`

      - `FederatedActor object`

        An external identity asserted by a trusted provider — a cloud-provider
        gateway or a customer-registered federation issuer — acting without an
        Anthropic-provisioned account or service account.

        - `type: optional "federated_actor"`

          default: federated_actor

        - `provider: Aws or Azure or Gcp or Oidc`

          - `Aws object`

            Asserting party: the AWS account the organization is bound to.

            - `type: optional "aws"`

              default: aws

            - `account_id: string`

            - `signed_principal: string`

              The AWS-signed ARN of the IAM principal that requested the token.

          - `Azure object`

            Asserting party: the Azure subscription the organization is bound to.

            - `type: optional "azure"`

              default: azure

            - `subscription_id: string`

          - `Gcp object`

            Asserting party: the GCP project the organization is bound to.

            - `type: optional "gcp"`

              default: gcp

            - `project_number: string`

          - `Oidc object`

            Asserting party: a customer-registered OIDC federation issuer.

            - `type: optional "oidc"`

              default: oidc

            - `issuer: optional string or null`

              The federation issuer's URL. Null when the presented credential failed verification.

        - `ip_address: optional string or null`

        - `subject: optional string or null`

          The provider's verified identifier for the caller; its form depends on the provider.

        - `user_agent: optional string or null`

      - `AttestedDeviceActor object`

        An attested mobile device authenticated via Apple App Attest.

        - `type: optional "attested_device_actor"`

          default: attested_device_actor

        - `external_client_id: string`

        - `kid_hash: string`

        - `ip_address: optional string or null`

        - `user_agent: optional string or null`

    - `token_id: string`

    - `id: optional string`

      Unique identifier for the activity e.g. 'activity_abcd1234'

    - `created_at: optional string`

      When this activity occurred.

      format: date-time

    - `organization_id: optional string or null`

      Organization ID this activity is associated with

    - `organization_uuid: optional string or null`

      Organization UUID where the activity occurred. Null when the activity is not tied to an organization (for example, login and logout events or calls to the Compliance API).

    - `token_name: optional string or null`

      Name the administrator gave the token when it was created, if any

  - `TunnelTokenRotated object`

    The Cloudflare connector secret for a tunnel was rotated.

    `tunnel_token_id` is the id of the *newly-issued* token. The previous
    token is invalidated by the rotation and its id is not recorded here.

    - `type: optional "tunnel_token_rotated"`

      default: tunnel_token_rotated

    - `actor: APIActor or UserActor or UnauthenticatedUserActor or 9 more`

      - `APIActor object`

        - `type: optional "api_actor"`

          default: api_actor

        - `api_key_id: string`

        - `ip_address: string`

        - `user_agent: string`

      - `UserActor object`

        - `type: optional "user_actor"`

          default: user_actor

        - `email_address: string`

          format: email

        - `ip_address: string`

        - `user_agent: string`

        - `user_id: string`

      - `UnauthenticatedUserActor object`

        - `type: optional "unauthenticated_user_actor"`

          default: unauthenticated_user_actor

        - `ip_address: string`

        - `user_agent: string`

        - `unauthenticated_email_address: optional string or null`

          format: email

      - `AnthropicActor object`

        - `type: optional "anthropic_actor"`

          default: anthropic_actor

        - `email_address: optional string or null`

          format: email

      - `SystemActor object`

        Automated background processing performed by Anthropic systems, acting
        without a user or customer credential.

        - `type: optional "system_actor"`

          default: system_actor

        - `service: optional string or null`

          Name of the automated process that performed the action, when known.

      - `AgentActor object`

        An agent acting under its own identity rather than a user's.

        - `type: optional "agent_actor"`

          default: agent_actor

        - `agent_id: string`

          The agent's ID, such as "cagt_01HX...".

      - `AdminAPIKeyActor object`

        - `type: optional "admin_api_key_actor"`

          default: admin_api_key_actor

        - `admin_api_key_id: string`

        - `ip_address: string`

        - `user_agent: string`

      - `ServiceAccountActor object`

        - `type: optional "service_account_actor"`

          default: service_account_actor

        - `ip_address: string`

        - `service_account_id: string`

        - `user_agent: string`

      - `ScimDirectorySyncActor object`

        - `type: optional "scim_directory_sync_actor"`

          default: scim_directory_sync_actor

        - `directory_id: string`

        - `workos_event_id: string`

        - `idp_connection_type: optional string or null`

      - `FederatedIdentityActor object`

        A federated external workload authenticated via a verified OIDC token.

        Carries the verified issuer, subject, and audience claims from the
        presented JWT.

        - `type: optional "federated_identity_actor"`

          default: federated_identity_actor

        - `issuer: string`

        - `subject: string`

        - `audience: optional array of string`

        - `ip_address: optional string or null`

        - `user_agent: optional string or null`

      - `FederatedActor object`

        An external identity asserted by a trusted provider — a cloud-provider
        gateway or a customer-registered federation issuer — acting without an
        Anthropic-provisioned account or service account.

        - `type: optional "federated_actor"`

          default: federated_actor

        - `provider: Aws or Azure or Gcp or Oidc`

          - `Aws object`

            Asserting party: the AWS account the organization is bound to.

            - `type: optional "aws"`

              default: aws

            - `account_id: string`

            - `signed_principal: string`

              The AWS-signed ARN of the IAM principal that requested the token.

          - `Azure object`

            Asserting party: the Azure subscription the organization is bound to.

            - `type: optional "azure"`

              default: azure

            - `subscription_id: string`

          - `Gcp object`

            Asserting party: the GCP project the organization is bound to.

            - `type: optional "gcp"`

              default: gcp

            - `project_number: string`

          - `Oidc object`

            Asserting party: a customer-registered OIDC federation issuer.

            - `type: optional "oidc"`

              default: oidc

            - `issuer: optional string or null`

              The federation issuer's URL. Null when the presented credential failed verification.

        - `ip_address: optional string or null`

        - `subject: optional string or null`

          The provider's verified identifier for the caller; its form depends on the provider.

        - `user_agent: optional string or null`

      - `AttestedDeviceActor object`

        An attested mobile device authenticated via Apple App Attest.

        - `type: optional "attested_device_actor"`

          default: attested_device_actor

        - `external_client_id: string`

        - `kid_hash: string`

        - `ip_address: optional string or null`

        - `user_agent: optional string or null`

    - `tunnel_id: string`

    - `tunnel_token_id: string`

    - `id: optional string`

      Unique identifier for the activity e.g. 'activity_abcd1234'

    - `created_at: optional string`

      When this activity occurred.

      format: date-time

    - `organization_id: optional string or null`

      Organization ID this activity is associated with

    - `organization_uuid: optional string or null`

      Organization UUID where the activity occurred. Null when the activity is not tied to an organization (for example, login and logout events or calls to the Compliance API).

    - `reason: optional string or null`

  - `TwoStepVerificationMethodAdded object`

    A two-step verification method was added to a user's account.

    - `type: optional "two_step_verification_method_added"`

      default: two_step_verification_method_added

    - `actor: APIActor or UserActor or UnauthenticatedUserActor or 9 more`

      - `APIActor object`

        - `type: optional "api_actor"`

          default: api_actor

        - `api_key_id: string`

        - `ip_address: string`

        - `user_agent: string`

      - `UserActor object`

        - `type: optional "user_actor"`

          default: user_actor

        - `email_address: string`

          format: email

        - `ip_address: string`

        - `user_agent: string`

        - `user_id: string`

      - `UnauthenticatedUserActor object`

        - `type: optional "unauthenticated_user_actor"`

          default: unauthenticated_user_actor

        - `ip_address: string`

        - `user_agent: string`

        - `unauthenticated_email_address: optional string or null`

          format: email

      - `AnthropicActor object`

        - `type: optional "anthropic_actor"`

          default: anthropic_actor

        - `email_address: optional string or null`

          format: email

      - `SystemActor object`

        Automated background processing performed by Anthropic systems, acting
        without a user or customer credential.

        - `type: optional "system_actor"`

          default: system_actor

        - `service: optional string or null`

          Name of the automated process that performed the action, when known.

      - `AgentActor object`

        An agent acting under its own identity rather than a user's.

        - `type: optional "agent_actor"`

          default: agent_actor

        - `agent_id: string`

          The agent's ID, such as "cagt_01HX...".

      - `AdminAPIKeyActor object`

        - `type: optional "admin_api_key_actor"`

          default: admin_api_key_actor

        - `admin_api_key_id: string`

        - `ip_address: string`

        - `user_agent: string`

      - `ServiceAccountActor object`

        - `type: optional "service_account_actor"`

          default: service_account_actor

        - `ip_address: string`

        - `service_account_id: string`

        - `user_agent: string`

      - `ScimDirectorySyncActor object`

        - `type: optional "scim_directory_sync_actor"`

          default: scim_directory_sync_actor

        - `directory_id: string`

        - `workos_event_id: string`

        - `idp_connection_type: optional string or null`

      - `FederatedIdentityActor object`

        A federated external workload authenticated via a verified OIDC token.

        Carries the verified issuer, subject, and audience claims from the
        presented JWT.

        - `type: optional "federated_identity_actor"`

          default: federated_identity_actor

        - `issuer: string`

        - `subject: string`

        - `audience: optional array of string`

        - `ip_address: optional string or null`

        - `user_agent: optional string or null`

      - `FederatedActor object`

        An external identity asserted by a trusted provider — a cloud-provider
        gateway or a customer-registered federation issuer — acting without an
        Anthropic-provisioned account or service account.

        - `type: optional "federated_actor"`

          default: federated_actor

        - `provider: Aws or Azure or Gcp or Oidc`

          - `Aws object`

            Asserting party: the AWS account the organization is bound to.

            - `type: optional "aws"`

              default: aws

            - `account_id: string`

            - `signed_principal: string`

              The AWS-signed ARN of the IAM principal that requested the token.

          - `Azure object`

            Asserting party: the Azure subscription the organization is bound to.

            - `type: optional "azure"`

              default: azure

            - `subscription_id: string`

          - `Gcp object`

            Asserting party: the GCP project the organization is bound to.

            - `type: optional "gcp"`

              default: gcp

            - `project_number: string`

          - `Oidc object`

            Asserting party: a customer-registered OIDC federation issuer.

            - `type: optional "oidc"`

              default: oidc

            - `issuer: optional string or null`

              The federation issuer's URL. Null when the presented credential failed verification.

        - `ip_address: optional string or null`

        - `subject: optional string or null`

          The provider's verified identifier for the caller; its form depends on the provider.

        - `user_agent: optional string or null`

      - `AttestedDeviceActor object`

        An attested mobile device authenticated via Apple App Attest.

        - `type: optional "attested_device_actor"`

          default: attested_device_actor

        - `external_client_id: string`

        - `kid_hash: string`

        - `ip_address: optional string or null`

        - `user_agent: optional string or null`

    - `method_id: string`

      Tagged ID of the two-step verification method that was added, e.g. "tsvm_...".

    - `method_type: "sms" or "unspecified"`

      The kind of two-step verification method that was added, where `sms` means codes sent by text message (values may be added over time).

      - `"sms"`

      - `"unspecified"`

    - `user_id: string`

      Tagged ID of the user whose two-step verification method was added, e.g. "user_01HX...".

    - `id: optional string`

      Unique identifier for the activity e.g. 'activity_abcd1234'

    - `created_at: optional string`

      When this activity occurred.

      format: date-time

    - `organization_id: optional string or null`

      Organization ID this activity is associated with

    - `organization_uuid: optional string or null`

      Organization UUID where the activity occurred. Null when the activity is not tied to an organization (for example, login and logout events or calls to the Compliance API).

  - `TwoStepVerificationMethodRemoved object`

    A two-step verification method was removed from a user's account.

    - `type: optional "two_step_verification_method_removed"`

      default: two_step_verification_method_removed

    - `actor: APIActor or UserActor or UnauthenticatedUserActor or 9 more`

      - `APIActor object`

        - `type: optional "api_actor"`

          default: api_actor

        - `api_key_id: string`

        - `ip_address: string`

        - `user_agent: string`

      - `UserActor object`

        - `type: optional "user_actor"`

          default: user_actor

        - `email_address: string`

          format: email

        - `ip_address: string`

        - `user_agent: string`

        - `user_id: string`

      - `UnauthenticatedUserActor object`

        - `type: optional "unauthenticated_user_actor"`

          default: unauthenticated_user_actor

        - `ip_address: string`

        - `user_agent: string`

        - `unauthenticated_email_address: optional string or null`

          format: email

      - `AnthropicActor object`

        - `type: optional "anthropic_actor"`

          default: anthropic_actor

        - `email_address: optional string or null`

          format: email

      - `SystemActor object`

        Automated background processing performed by Anthropic systems, acting
        without a user or customer credential.

        - `type: optional "system_actor"`

          default: system_actor

        - `service: optional string or null`

          Name of the automated process that performed the action, when known.

      - `AgentActor object`

        An agent acting under its own identity rather than a user's.

        - `type: optional "agent_actor"`

          default: agent_actor

        - `agent_id: string`

          The agent's ID, such as "cagt_01HX...".

      - `AdminAPIKeyActor object`

        - `type: optional "admin_api_key_actor"`

          default: admin_api_key_actor

        - `admin_api_key_id: string`

        - `ip_address: string`

        - `user_agent: string`

      - `ServiceAccountActor object`

        - `type: optional "service_account_actor"`

          default: service_account_actor

        - `ip_address: string`

        - `service_account_id: string`

        - `user_agent: string`

      - `ScimDirectorySyncActor object`

        - `type: optional "scim_directory_sync_actor"`

          default: scim_directory_sync_actor

        - `directory_id: string`

        - `workos_event_id: string`

        - `idp_connection_type: optional string or null`

      - `FederatedIdentityActor object`

        A federated external workload authenticated via a verified OIDC token.

        Carries the verified issuer, subject, and audience claims from the
        presented JWT.

        - `type: optional "federated_identity_actor"`

          default: federated_identity_actor

        - `issuer: string`

        - `subject: string`

        - `audience: optional array of string`

        - `ip_address: optional string or null`

        - `user_agent: optional string or null`

      - `FederatedActor object`

        An external identity asserted by a trusted provider — a cloud-provider
        gateway or a customer-registered federation issuer — acting without an
        Anthropic-provisioned account or service account.

        - `type: optional "federated_actor"`

          default: federated_actor

        - `provider: Aws or Azure or Gcp or Oidc`

          - `Aws object`

            Asserting party: the AWS account the organization is bound to.

            - `type: optional "aws"`

              default: aws

            - `account_id: string`

            - `signed_principal: string`

              The AWS-signed ARN of the IAM principal that requested the token.

          - `Azure object`

            Asserting party: the Azure subscription the organization is bound to.

            - `type: optional "azure"`

              default: azure

            - `subscription_id: string`

          - `Gcp object`

            Asserting party: the GCP project the organization is bound to.

            - `type: optional "gcp"`

              default: gcp

            - `project_number: string`

          - `Oidc object`

            Asserting party: a customer-registered OIDC federation issuer.

            - `type: optional "oidc"`

              default: oidc

            - `issuer: optional string or null`

              The federation issuer's URL. Null when the presented credential failed verification.

        - `ip_address: optional string or null`

        - `subject: optional string or null`

          The provider's verified identifier for the caller; its form depends on the provider.

        - `user_agent: optional string or null`

      - `AttestedDeviceActor object`

        An attested mobile device authenticated via Apple App Attest.

        - `type: optional "attested_device_actor"`

          default: attested_device_actor

        - `external_client_id: string`

        - `kid_hash: string`

        - `ip_address: optional string or null`

        - `user_agent: optional string or null`

    - `method_id: string`

      Tagged ID of the two-step verification method that was removed, e.g. "tsvm_...".

    - `method_type: "sms" or "unspecified"`

      The kind of two-step verification method that was removed, where `sms` means codes sent by text message (values may be added over time).

      - `"sms"`

      - `"unspecified"`

    - `user_id: string`

      Tagged ID of the user whose two-step verification method was removed, e.g. "user_01HX...".

    - `id: optional string`

      Unique identifier for the activity e.g. 'activity_abcd1234'

    - `created_at: optional string`

      When this activity occurred.

      format: date-time

    - `organization_id: optional string or null`

      Organization ID this activity is associated with

    - `organization_uuid: optional string or null`

      Organization UUID where the activity occurred. Null when the activity is not tied to an organization (for example, login and logout events or calls to the Compliance API).

  - `UserConsentRecorded object`

    User granted a consent for a specific entity (e.g. consumer health consent for an MCP server).

    - `type: optional "user_consent_recorded"`

      default: user_consent_recorded

    - `actor: APIActor or UserActor or UnauthenticatedUserActor or 9 more`

      - `APIActor object`

        - `type: optional "api_actor"`

          default: api_actor

        - `api_key_id: string`

        - `ip_address: string`

        - `user_agent: string`

      - `UserActor object`

        - `type: optional "user_actor"`

          default: user_actor

        - `email_address: string`

          format: email

        - `ip_address: string`

        - `user_agent: string`

        - `user_id: string`

      - `UnauthenticatedUserActor object`

        - `type: optional "unauthenticated_user_actor"`

          default: unauthenticated_user_actor

        - `ip_address: string`

        - `user_agent: string`

        - `unauthenticated_email_address: optional string or null`

          format: email

      - `AnthropicActor object`

        - `type: optional "anthropic_actor"`

          default: anthropic_actor

        - `email_address: optional string or null`

          format: email

      - `SystemActor object`

        Automated background processing performed by Anthropic systems, acting
        without a user or customer credential.

        - `type: optional "system_actor"`

          default: system_actor

        - `service: optional string or null`

          Name of the automated process that performed the action, when known.

      - `AgentActor object`

        An agent acting under its own identity rather than a user's.

        - `type: optional "agent_actor"`

          default: agent_actor

        - `agent_id: string`

          The agent's ID, such as "cagt_01HX...".

      - `AdminAPIKeyActor object`

        - `type: optional "admin_api_key_actor"`

          default: admin_api_key_actor

        - `admin_api_key_id: string`

        - `ip_address: string`

        - `user_agent: string`

      - `ServiceAccountActor object`

        - `type: optional "service_account_actor"`

          default: service_account_actor

        - `ip_address: string`

        - `service_account_id: string`

        - `user_agent: string`

      - `ScimDirectorySyncActor object`

        - `type: optional "scim_directory_sync_actor"`

          default: scim_directory_sync_actor

        - `directory_id: string`

        - `workos_event_id: string`

        - `idp_connection_type: optional string or null`

      - `FederatedIdentityActor object`

        A federated external workload authenticated via a verified OIDC token.

        Carries the verified issuer, subject, and audience claims from the
        presented JWT.

        - `type: optional "federated_identity_actor"`

          default: federated_identity_actor

        - `issuer: string`

        - `subject: string`

        - `audience: optional array of string`

        - `ip_address: optional string or null`

        - `user_agent: optional string or null`

      - `FederatedActor object`

        An external identity asserted by a trusted provider — a cloud-provider
        gateway or a customer-registered federation issuer — acting without an
        Anthropic-provisioned account or service account.

        - `type: optional "federated_actor"`

          default: federated_actor

        - `provider: Aws or Azure or Gcp or Oidc`

          - `Aws object`

            Asserting party: the AWS account the organization is bound to.

            - `type: optional "aws"`

              default: aws

            - `account_id: string`

            - `signed_principal: string`

              The AWS-signed ARN of the IAM principal that requested the token.

          - `Azure object`

            Asserting party: the Azure subscription the organization is bound to.

            - `type: optional "azure"`

              default: azure

            - `subscription_id: string`

          - `Gcp object`

            Asserting party: the GCP project the organization is bound to.

            - `type: optional "gcp"`

              default: gcp

            - `project_number: string`

          - `Oidc object`

            Asserting party: a customer-registered OIDC federation issuer.

            - `type: optional "oidc"`

              default: oidc

            - `issuer: optional string or null`

              The federation issuer's URL. Null when the presented credential failed verification.

        - `ip_address: optional string or null`

        - `subject: optional string or null`

          The provider's verified identifier for the caller; its form depends on the provider.

        - `user_agent: optional string or null`

      - `AttestedDeviceActor object`

        An attested mobile device authenticated via Apple App Attest.

        - `type: optional "attested_device_actor"`

          default: attested_device_actor

        - `external_client_id: string`

        - `kid_hash: string`

        - `ip_address: optional string or null`

        - `user_agent: optional string or null`

    - `consent_type: string`

      What was consented to, e.g. `commercial_terms` when the organization's primary owner accepted the Commercial Terms

    - `entity_id: string`

    - `entity_type: string`

    - `id: optional string`

      Unique identifier for the activity e.g. 'activity_abcd1234'

    - `created_at: optional string`

      When this activity occurred.

      format: date-time

    - `organization_id: optional string or null`

      Organization ID this activity is associated with

    - `organization_uuid: optional string or null`

      Organization UUID where the activity occurred. Null when the activity is not tied to an organization (for example, login and logout events or calls to the Compliance API).

  - `UserConsentRevoked object`

    User revoked a previously granted consent for a specific entity.

    - `type: optional "user_consent_revoked"`

      default: user_consent_revoked

    - `actor: APIActor or UserActor or UnauthenticatedUserActor or 9 more`

      - `APIActor object`

        - `type: optional "api_actor"`

          default: api_actor

        - `api_key_id: string`

        - `ip_address: string`

        - `user_agent: string`

      - `UserActor object`

        - `type: optional "user_actor"`

          default: user_actor

        - `email_address: string`

          format: email

        - `ip_address: string`

        - `user_agent: string`

        - `user_id: string`

      - `UnauthenticatedUserActor object`

        - `type: optional "unauthenticated_user_actor"`

          default: unauthenticated_user_actor

        - `ip_address: string`

        - `user_agent: string`

        - `unauthenticated_email_address: optional string or null`

          format: email

      - `AnthropicActor object`

        - `type: optional "anthropic_actor"`

          default: anthropic_actor

        - `email_address: optional string or null`

          format: email

      - `SystemActor object`

        Automated background processing performed by Anthropic systems, acting
        without a user or customer credential.

        - `type: optional "system_actor"`

          default: system_actor

        - `service: optional string or null`

          Name of the automated process that performed the action, when known.

      - `AgentActor object`

        An agent acting under its own identity rather than a user's.

        - `type: optional "agent_actor"`

          default: agent_actor

        - `agent_id: string`

          The agent's ID, such as "cagt_01HX...".

      - `AdminAPIKeyActor object`

        - `type: optional "admin_api_key_actor"`

          default: admin_api_key_actor

        - `admin_api_key_id: string`

        - `ip_address: string`

        - `user_agent: string`

      - `ServiceAccountActor object`

        - `type: optional "service_account_actor"`

          default: service_account_actor

        - `ip_address: string`

        - `service_account_id: string`

        - `user_agent: string`

      - `ScimDirectorySyncActor object`

        - `type: optional "scim_directory_sync_actor"`

          default: scim_directory_sync_actor

        - `directory_id: string`

        - `workos_event_id: string`

        - `idp_connection_type: optional string or null`

      - `FederatedIdentityActor object`

        A federated external workload authenticated via a verified OIDC token.

        Carries the verified issuer, subject, and audience claims from the
        presented JWT.

        - `type: optional "federated_identity_actor"`

          default: federated_identity_actor

        - `issuer: string`

        - `subject: string`

        - `audience: optional array of string`

        - `ip_address: optional string or null`

        - `user_agent: optional string or null`

      - `FederatedActor object`

        An external identity asserted by a trusted provider — a cloud-provider
        gateway or a customer-registered federation issuer — acting without an
        Anthropic-provisioned account or service account.

        - `type: optional "federated_actor"`

          default: federated_actor

        - `provider: Aws or Azure or Gcp or Oidc`

          - `Aws object`

            Asserting party: the AWS account the organization is bound to.

            - `type: optional "aws"`

              default: aws

            - `account_id: string`

            - `signed_principal: string`

              The AWS-signed ARN of the IAM principal that requested the token.

          - `Azure object`

            Asserting party: the Azure subscription the organization is bound to.

            - `type: optional "azure"`

              default: azure

            - `subscription_id: string`

          - `Gcp object`

            Asserting party: the GCP project the organization is bound to.

            - `type: optional "gcp"`

              default: gcp

            - `project_number: string`

          - `Oidc object`

            Asserting party: a customer-registered OIDC federation issuer.

            - `type: optional "oidc"`

              default: oidc

            - `issuer: optional string or null`

              The federation issuer's URL. Null when the presented credential failed verification.

        - `ip_address: optional string or null`

        - `subject: optional string or null`

          The provider's verified identifier for the caller; its form depends on the provider.

        - `user_agent: optional string or null`

      - `AttestedDeviceActor object`

        An attested mobile device authenticated via Apple App Attest.

        - `type: optional "attested_device_actor"`

          default: attested_device_actor

        - `external_client_id: string`

        - `kid_hash: string`

        - `ip_address: optional string or null`

        - `user_agent: optional string or null`

    - `id: optional string`

      Unique identifier for the activity e.g. 'activity_abcd1234'

    - `consent_id: optional string or null`

    - `consent_type: optional string or null`

    - `created_at: optional string`

      When this activity occurred.

      format: date-time

    - `entity_id: optional string or null`

    - `entity_type: optional string or null`

    - `organization_id: optional string or null`

      Organization ID this activity is associated with

    - `organization_uuid: optional string or null`

      Organization UUID where the activity occurred. Null when the activity is not tied to an organization (for example, login and logout events or calls to the Compliance API).

  - `ClaudeUserRoleUpdated object`

    A user's role within the organization was changed, or the user was added to or removed from the organization.

    - `type: optional "claude_user_role_updated"`

      default: claude_user_role_updated

    - `actor: APIActor or UserActor or UnauthenticatedUserActor or 9 more`

      - `APIActor object`

        - `type: optional "api_actor"`

          default: api_actor

        - `api_key_id: string`

        - `ip_address: string`

        - `user_agent: string`

      - `UserActor object`

        - `type: optional "user_actor"`

          default: user_actor

        - `email_address: string`

          format: email

        - `ip_address: string`

        - `user_agent: string`

        - `user_id: string`

      - `UnauthenticatedUserActor object`

        - `type: optional "unauthenticated_user_actor"`

          default: unauthenticated_user_actor

        - `ip_address: string`

        - `user_agent: string`

        - `unauthenticated_email_address: optional string or null`

          format: email

      - `AnthropicActor object`

        - `type: optional "anthropic_actor"`

          default: anthropic_actor

        - `email_address: optional string or null`

          format: email

      - `SystemActor object`

        Automated background processing performed by Anthropic systems, acting
        without a user or customer credential.

        - `type: optional "system_actor"`

          default: system_actor

        - `service: optional string or null`

          Name of the automated process that performed the action, when known.

      - `AgentActor object`

        An agent acting under its own identity rather than a user's.

        - `type: optional "agent_actor"`

          default: agent_actor

        - `agent_id: string`

          The agent's ID, such as "cagt_01HX...".

      - `AdminAPIKeyActor object`

        - `type: optional "admin_api_key_actor"`

          default: admin_api_key_actor

        - `admin_api_key_id: string`

        - `ip_address: string`

        - `user_agent: string`

      - `ServiceAccountActor object`

        - `type: optional "service_account_actor"`

          default: service_account_actor

        - `ip_address: string`

        - `service_account_id: string`

        - `user_agent: string`

      - `ScimDirectorySyncActor object`

        - `type: optional "scim_directory_sync_actor"`

          default: scim_directory_sync_actor

        - `directory_id: string`

        - `workos_event_id: string`

        - `idp_connection_type: optional string or null`

      - `FederatedIdentityActor object`

        A federated external workload authenticated via a verified OIDC token.

        Carries the verified issuer, subject, and audience claims from the
        presented JWT.

        - `type: optional "federated_identity_actor"`

          default: federated_identity_actor

        - `issuer: string`

        - `subject: string`

        - `audience: optional array of string`

        - `ip_address: optional string or null`

        - `user_agent: optional string or null`

      - `FederatedActor object`

        An external identity asserted by a trusted provider — a cloud-provider
        gateway or a customer-registered federation issuer — acting without an
        Anthropic-provisioned account or service account.

        - `type: optional "federated_actor"`

          default: federated_actor

        - `provider: Aws or Azure or Gcp or Oidc`

          - `Aws object`

            Asserting party: the AWS account the organization is bound to.

            - `type: optional "aws"`

              default: aws

            - `account_id: string`

            - `signed_principal: string`

              The AWS-signed ARN of the IAM principal that requested the token.

          - `Azure object`

            Asserting party: the Azure subscription the organization is bound to.

            - `type: optional "azure"`

              default: azure

            - `subscription_id: string`

          - `Gcp object`

            Asserting party: the GCP project the organization is bound to.

            - `type: optional "gcp"`

              default: gcp

            - `project_number: string`

          - `Oidc object`

            Asserting party: a customer-registered OIDC federation issuer.

            - `type: optional "oidc"`

              default: oidc

            - `issuer: optional string or null`

              The federation issuer's URL. Null when the presented credential failed verification.

        - `ip_address: optional string or null`

        - `subject: optional string or null`

          The provider's verified identifier for the caller; its form depends on the provider.

        - `user_agent: optional string or null`

      - `AttestedDeviceActor object`

        An attested mobile device authenticated via Apple App Attest.

        - `type: optional "attested_device_actor"`

          default: attested_device_actor

        - `external_client_id: string`

        - `kid_hash: string`

        - `ip_address: optional string or null`

        - `user_agent: optional string or null`

    - `user_email: string`

      Email of the user whose role was changed

    - `user_id: string`

      ID of the user whose role was changed

    - `id: optional string`

      Unique identifier for the activity e.g. 'activity_abcd1234'

    - `created_at: optional string`

      When this activity occurred.

      format: date-time

    - `current_role: optional string or null`

      If null, then user was removed from the Organization

    - `organization_id: optional string or null`

      Organization ID this activity is associated with

    - `organization_uuid: optional string or null`

      Organization UUID where the activity occurred. Null when the activity is not tied to an organization (for example, login and logout events or calls to the Compliance API).

    - `previous_role: optional string or null`

      If null, then user was added to the Organization

  - `ClaudeUserSettingsUpdated object`

    User updated their personal settings. Only changes to `account_advisor_memory_enabled`, `analysis_tool_enabled`, `artifacts_enabled`, `claude_code_pr_steward_enabled`, `claude_code_pr_steward_instructions`, `claude_code_workflows_enabled`, `cli_op_permissions_enabled`, `conversation_preferences`, `cowork_global_instructions`, `enabled_saffron` (memory, when saved for one organization), `google_calendar_integration_enabled`, `mcp_tools_enabled`, `past_chat_search_enabled` (when saved for one organization) and `web_search_enabled` are recorded; older events may also list other settings. The `previous_value` and `current_value` of `mcp_tools_enabled` can be null or absent, and are always null when `organization_id` is null.

    - `type: optional "claude_user_settings_updated"`

      default: claude_user_settings_updated

    - `actor: APIActor or UserActor or UnauthenticatedUserActor or 9 more`

      - `APIActor object`

        - `type: optional "api_actor"`

          default: api_actor

        - `api_key_id: string`

        - `ip_address: string`

        - `user_agent: string`

      - `UserActor object`

        - `type: optional "user_actor"`

          default: user_actor

        - `email_address: string`

          format: email

        - `ip_address: string`

        - `user_agent: string`

        - `user_id: string`

      - `UnauthenticatedUserActor object`

        - `type: optional "unauthenticated_user_actor"`

          default: unauthenticated_user_actor

        - `ip_address: string`

        - `user_agent: string`

        - `unauthenticated_email_address: optional string or null`

          format: email

      - `AnthropicActor object`

        - `type: optional "anthropic_actor"`

          default: anthropic_actor

        - `email_address: optional string or null`

          format: email

      - `SystemActor object`

        Automated background processing performed by Anthropic systems, acting
        without a user or customer credential.

        - `type: optional "system_actor"`

          default: system_actor

        - `service: optional string or null`

          Name of the automated process that performed the action, when known.

      - `AgentActor object`

        An agent acting under its own identity rather than a user's.

        - `type: optional "agent_actor"`

          default: agent_actor

        - `agent_id: string`

          The agent's ID, such as "cagt_01HX...".

      - `AdminAPIKeyActor object`

        - `type: optional "admin_api_key_actor"`

          default: admin_api_key_actor

        - `admin_api_key_id: string`

        - `ip_address: string`

        - `user_agent: string`

      - `ServiceAccountActor object`

        - `type: optional "service_account_actor"`

          default: service_account_actor

        - `ip_address: string`

        - `service_account_id: string`

        - `user_agent: string`

      - `ScimDirectorySyncActor object`

        - `type: optional "scim_directory_sync_actor"`

          default: scim_directory_sync_actor

        - `directory_id: string`

        - `workos_event_id: string`

        - `idp_connection_type: optional string or null`

      - `FederatedIdentityActor object`

        A federated external workload authenticated via a verified OIDC token.

        Carries the verified issuer, subject, and audience claims from the
        presented JWT.

        - `type: optional "federated_identity_actor"`

          default: federated_identity_actor

        - `issuer: string`

        - `subject: string`

        - `audience: optional array of string`

        - `ip_address: optional string or null`

        - `user_agent: optional string or null`

      - `FederatedActor object`

        An external identity asserted by a trusted provider — a cloud-provider
        gateway or a customer-registered federation issuer — acting without an
        Anthropic-provisioned account or service account.

        - `type: optional "federated_actor"`

          default: federated_actor

        - `provider: Aws or Azure or Gcp or Oidc`

          - `Aws object`

            Asserting party: the AWS account the organization is bound to.

            - `type: optional "aws"`

              default: aws

            - `account_id: string`

            - `signed_principal: string`

              The AWS-signed ARN of the IAM principal that requested the token.

          - `Azure object`

            Asserting party: the Azure subscription the organization is bound to.

            - `type: optional "azure"`

              default: azure

            - `subscription_id: string`

          - `Gcp object`

            Asserting party: the GCP project the organization is bound to.

            - `type: optional "gcp"`

              default: gcp

            - `project_number: string`

          - `Oidc object`

            Asserting party: a customer-registered OIDC federation issuer.

            - `type: optional "oidc"`

              default: oidc

            - `issuer: optional string or null`

              The federation issuer's URL. Null when the presented credential failed verification.

        - `ip_address: optional string or null`

        - `subject: optional string or null`

          The provider's verified identifier for the caller; its form depends on the provider.

        - `user_agent: optional string or null`

      - `AttestedDeviceActor object`

        An attested mobile device authenticated via Apple App Attest.

        - `type: optional "attested_device_actor"`

          default: attested_device_actor

        - `external_client_id: string`

        - `kid_hash: string`

        - `ip_address: optional string or null`

        - `user_agent: optional string or null`

    - `updates: array of FullName or DisplayName or ArtifactsEnabled or 24 more`

      - `FullName object`

        The full name setting was changed.

        - `type: optional "full_name"`

          default: full_name

        - `current_value: optional string or null`

          Setting value immediately after this change

        - `previous_value: optional string or null`

          Setting value immediately before this change

      - `DisplayName object`

        The display name setting was changed.

        - `type: optional "display_name"`

          default: display_name

        - `current_value: optional string or null`

          Setting value immediately after this change

        - `previous_value: optional string or null`

          Setting value immediately before this change

      - `ArtifactsEnabled object`

        The artifacts setting was changed.

        - `type: optional "artifacts_enabled"`

          default: artifacts_enabled

        - `current_value: optional boolean or null`

          Setting value immediately after this change

        - `previous_value: optional boolean or null`

          Setting value immediately before this change

      - `LatexEnabled object`

        The LaTeX setting was changed.

        - `type: optional "latex_enabled"`

          default: latex_enabled

        - `current_value: optional boolean or null`

          Setting value immediately after this change

        - `previous_value: optional boolean or null`

          Setting value immediately before this change

      - `AnalysisToolEnabled object`

        The analysis tool setting was changed.

        - `type: optional "analysis_tool_enabled"`

          default: analysis_tool_enabled

        - `current_value: optional boolean or null`

          Setting value immediately after this change

        - `previous_value: optional boolean or null`

          Setting value immediately before this change

      - `ChatSuggestionsEnabled object`

        The chat suggestions setting was changed.

        - `type: optional "chat_suggestions_enabled"`

          default: chat_suggestions_enabled

        - `current_value: optional boolean or null`

          Setting value immediately after this change

        - `previous_value: optional boolean or null`

          Setting value immediately before this change

      - `MultimodalPdfsEnabled object`

        The multimodal PDFs setting was changed.

        - `type: optional "multimodal_pdfs_enabled"`

          default: multimodal_pdfs_enabled

        - `current_value: optional boolean or null`

          Setting value immediately after this change

        - `previous_value: optional boolean or null`

          Setting value immediately before this change

      - `GdriveEnabled object`

        The Google Drive setting was changed.

        - `type: optional "gdrive_enabled"`

          default: gdrive_enabled

        - `current_value: optional boolean or null`

          Setting value immediately after this change

        - `previous_value: optional boolean or null`

          Setting value immediately before this change

      - `WebSearchEnabled object`

        The web search setting was changed.

        - `type: optional "web_search_enabled"`

          default: web_search_enabled

        - `current_value: optional boolean or null`

          Setting value immediately after this change

        - `previous_value: optional boolean or null`

          Setting value immediately before this change

      - `GeolocationEnabled object`

        The geolocation setting was changed.

        - `type: optional "geolocation_enabled"`

          default: geolocation_enabled

        - `current_value: optional boolean or null`

          Setting value immediately after this change

        - `previous_value: optional boolean or null`

          Setting value immediately before this change

      - `EnabledSaffron object`

        The user's own memory setting changed in the organization that the event names; a missing or null value means that the user's stored settings don't decide it, so the default applies, and the organization's settings can keep memory off regardless.

        - `type: optional "enabled_saffron"`

          default: enabled_saffron

        - `current_value: optional boolean or null`

          Setting value immediately after this change

        - `previous_value: optional boolean or null`

          Setting value immediately before this change

      - `AccountAdvisorMemoryEnabled object`

        The user changed their own setting that turns the account advisor's memory on or off, in the organization named in the event.

        - `type: optional "account_advisor_memory_enabled"`

          default: account_advisor_memory_enabled

        - `current_value: optional boolean or null`

          Setting value immediately after this change

        - `previous_value: optional boolean or null`

          Setting value immediately before this change

      - `McpToolsEnabled object`

        The MCP tools setting was changed.

        When the activity's `organization_id` is null, `previous_value` and
        `current_value` are always null: the change is recorded, but its values are
        not returned. When `organization_id` is set, they may list only the tools
        that changed, or be null or absent: this setting covers all of the user's
        organizations, so some changes are recorded without their values.

        - `type: optional "mcp_tools_enabled"`

          default: mcp_tools_enabled

        - `current_value: optional map[boolean] or null`

          Setting value immediately after this change

        - `previous_value: optional map[boolean] or null`

          Setting value immediately before this change

      - `CliOpPermissionsEnabled object`

        The CLI operation permissions setting was changed.

        - `type: optional "cli_op_permissions_enabled"`

          default: cli_op_permissions_enabled

        - `current_value: optional map[string] or null`

          Setting value immediately after this change

        - `previous_value: optional map[string] or null`

          Setting value immediately before this change

      - `GoogleDriveSearchEnabled object`

        The Google Drive search setting was changed.

        - `type: optional "google_drive_search_enabled"`

          default: google_drive_search_enabled

        - `current_value: optional boolean or null`

          Setting value immediately after this change

        - `previous_value: optional boolean or null`

          Setting value immediately before this change

      - `GmailIntegrationEnabled object`

        The Gmail integration setting was changed.

        - `type: optional "gmail_integration_enabled"`

          default: gmail_integration_enabled

        - `current_value: optional boolean or null`

          Setting value immediately after this change

        - `previous_value: optional boolean or null`

          Setting value immediately before this change

      - `GoogleCalendarIntegrationEnabled object`

        The Google Calendar integration setting was changed.

        - `type: optional "google_calendar_integration_enabled"`

          default: google_calendar_integration_enabled

        - `current_value: optional boolean or null`

          Setting value immediately after this change

        - `previous_value: optional boolean or null`

          Setting value immediately before this change

      - `ThinkingModeEnabled object`

        The thinking mode setting was changed.

        - `type: optional "thinking_mode_enabled"`

          default: thinking_mode_enabled

        - `current_value: optional "adaptive" or "extended" or "off" or "unspecified" or null`

          Setting value immediately after this change

          - `"adaptive"`

          - `"extended"`

          - `"off"`

          - `"unspecified"`

        - `previous_value: optional "adaptive" or "extended" or "off" or "unspecified" or null`

          Setting value immediately before this change

          - `"adaptive"`

          - `"extended"`

          - `"off"`

          - `"unspecified"`

      - `ResearchModeEnabled object`

        The research mode setting was changed.

        - `type: optional "research_mode_enabled"`

          default: research_mode_enabled

        - `current_value: optional boolean or null`

          Setting value immediately after this change

        - `previous_value: optional boolean or null`

          Setting value immediately before this change

      - `ComputerUseEnabled object`

        The computer use setting was changed.

        - `type: optional "computer_use_enabled"`

          default: computer_use_enabled

        - `current_value: optional boolean or null`

          Setting value immediately after this change

        - `previous_value: optional boolean or null`

          Setting value immediately before this change

      - `ClaudeAPIInArtifactsEnabled object`

        The Claude API in Artifacts setting was changed.

        - `type: optional "claude_api_in_artifacts_enabled"`

          default: claude_api_in_artifacts_enabled

        - `current_value: optional boolean or null`

          Setting value immediately after this change

        - `previous_value: optional boolean or null`

          Setting value immediately before this change

      - `ConversationPreferences object`

        The 'conversation_preferences' for the user were updated. Values omitted.

        - `type: optional "conversation_preferences"`

          default: conversation_preferences

      - `CoworkGlobalInstructions object`

        The Cowork global instructions were updated. Values omitted.

        - `type: optional "cowork_global_instructions"`

          default: cowork_global_instructions

      - `PastChatSearchEnabled object`

        The user's own past-chat search setting, which lets Claude search and reference their past chats, changed in the organization that the event names; a missing or null value means that the user has no on or off stored for that organization, so a default applies, and the feature can stay unavailable there regardless.

        - `type: optional "past_chat_search_enabled"`

          default: past_chat_search_enabled

        - `current_value: optional boolean or null`

          Setting value immediately after this change

        - `previous_value: optional boolean or null`

          Setting value immediately before this change

      - `ClaudeCodeWorkflowsEnabled object`

        The Claude Code Workflows setting for cloud sessions was changed for the user.

        - `type: optional "claude_code_workflows_enabled"`

          default: claude_code_workflows_enabled

        - `current_value: optional boolean or null`

          Setting value immediately after this change

        - `previous_value: optional boolean or null`

          Setting value immediately before this change

      - `ClaudeCodePrStewardEnabled object`

        The user's own PR Steward setting, which lets Claude look after their pull requests, was changed.

        - `type: optional "claude_code_pr_steward_enabled"`

          default: claude_code_pr_steward_enabled

        - `current_value: optional boolean or null`

          Setting value immediately after this change

        - `previous_value: optional boolean or null`

          Setting value immediately before this change; missing or null means that the user had saved no setting, so the organization's applied.

      - `ClaudeCodePrStewardInstructions object`

        The user's own instructions for PR Steward were updated. Values omitted.

        - `type: optional "claude_code_pr_steward_instructions"`

          default: claude_code_pr_steward_instructions

    - `id: optional string`

      Unique identifier for the activity e.g. 'activity_abcd1234'

    - `created_at: optional string`

      When this activity occurred.

      format: date-time

    - `organization_id: optional string or null`

      Organization ID this activity is associated with

    - `organization_uuid: optional string or null`

      Organization UUID where the activity occurred. Null when the activity is not tied to an organization (for example, login and logout events or calls to the Compliance API).

  - `VerificationEvidenceSubmitted object`

    Verification evidence was submitted for an organization's verification.

    - `type: optional "verification_evidence_submitted"`

      default: verification_evidence_submitted

    - `actor: APIActor or UserActor or UnauthenticatedUserActor or 9 more`

      - `APIActor object`

        - `type: optional "api_actor"`

          default: api_actor

        - `api_key_id: string`

        - `ip_address: string`

        - `user_agent: string`

      - `UserActor object`

        - `type: optional "user_actor"`

          default: user_actor

        - `email_address: string`

          format: email

        - `ip_address: string`

        - `user_agent: string`

        - `user_id: string`

      - `UnauthenticatedUserActor object`

        - `type: optional "unauthenticated_user_actor"`

          default: unauthenticated_user_actor

        - `ip_address: string`

        - `user_agent: string`

        - `unauthenticated_email_address: optional string or null`

          format: email

      - `AnthropicActor object`

        - `type: optional "anthropic_actor"`

          default: anthropic_actor

        - `email_address: optional string or null`

          format: email

      - `SystemActor object`

        Automated background processing performed by Anthropic systems, acting
        without a user or customer credential.

        - `type: optional "system_actor"`

          default: system_actor

        - `service: optional string or null`

          Name of the automated process that performed the action, when known.

      - `AgentActor object`

        An agent acting under its own identity rather than a user's.

        - `type: optional "agent_actor"`

          default: agent_actor

        - `agent_id: string`

          The agent's ID, such as "cagt_01HX...".

      - `AdminAPIKeyActor object`

        - `type: optional "admin_api_key_actor"`

          default: admin_api_key_actor

        - `admin_api_key_id: string`

        - `ip_address: string`

        - `user_agent: string`

      - `ServiceAccountActor object`

        - `type: optional "service_account_actor"`

          default: service_account_actor

        - `ip_address: string`

        - `service_account_id: string`

        - `user_agent: string`

      - `ScimDirectorySyncActor object`

        - `type: optional "scim_directory_sync_actor"`

          default: scim_directory_sync_actor

        - `directory_id: string`

        - `workos_event_id: string`

        - `idp_connection_type: optional string or null`

      - `FederatedIdentityActor object`

        A federated external workload authenticated via a verified OIDC token.

        Carries the verified issuer, subject, and audience claims from the
        presented JWT.

        - `type: optional "federated_identity_actor"`

          default: federated_identity_actor

        - `issuer: string`

        - `subject: string`

        - `audience: optional array of string`

        - `ip_address: optional string or null`

        - `user_agent: optional string or null`

      - `FederatedActor object`

        An external identity asserted by a trusted provider — a cloud-provider
        gateway or a customer-registered federation issuer — acting without an
        Anthropic-provisioned account or service account.

        - `type: optional "federated_actor"`

          default: federated_actor

        - `provider: Aws or Azure or Gcp or Oidc`

          - `Aws object`

            Asserting party: the AWS account the organization is bound to.

            - `type: optional "aws"`

              default: aws

            - `account_id: string`

            - `signed_principal: string`

              The AWS-signed ARN of the IAM principal that requested the token.

          - `Azure object`

            Asserting party: the Azure subscription the organization is bound to.

            - `type: optional "azure"`

              default: azure

            - `subscription_id: string`

          - `Gcp object`

            Asserting party: the GCP project the organization is bound to.

            - `type: optional "gcp"`

              default: gcp

            - `project_number: string`

          - `Oidc object`

            Asserting party: a customer-registered OIDC federation issuer.

            - `type: optional "oidc"`

              default: oidc

            - `issuer: optional string or null`

              The federation issuer's URL. Null when the presented credential failed verification.

        - `ip_address: optional string or null`

        - `subject: optional string or null`

          The provider's verified identifier for the caller; its form depends on the provider.

        - `user_agent: optional string or null`

      - `AttestedDeviceActor object`

        An attested mobile device authenticated via Apple App Attest.

        - `type: optional "attested_device_actor"`

          default: attested_device_actor

        - `external_client_id: string`

        - `kid_hash: string`

        - `ip_address: optional string or null`

        - `user_agent: optional string or null`

    - `verification_id: string`

      Tagged ID of the verification the evidence was submitted for.

    - `verification_type: string`

      The type of verification the evidence was submitted for.

    - `id: optional string`

      Unique identifier for the activity e.g. 'activity_abcd1234'

    - `created_at: optional string`

      When this activity occurred.

      format: date-time

    - `organization_id: optional string or null`

      Organization ID this activity is associated with

    - `organization_uuid: optional string or null`

      Organization UUID where the activity occurred. Null when the activity is not tied to an organization (for example, login and logout events or calls to the Compliance API).

  - `VerificationPortalAccountLinked object`

    An account was linked to the organization in the Verification Portal.

    - `type: optional "verification_portal_account_linked"`

      default: verification_portal_account_linked

    - `account_id: string`

      The account that was linked: an AWS account ID, a Google Cloud project number, or a user profile ID, e.g. "uprof_01HX...".

    - `account_type: "aws_account" or "google_cloud_project" or "unspecified" or "user_profile"`

      The kind of account that was linked (values may be added over time).

      - `"aws_account"`

      - `"google_cloud_project"`

      - `"unspecified"`

      - `"user_profile"`

    - `actor: APIActor or UserActor or UnauthenticatedUserActor or 9 more`

      - `APIActor object`

        - `type: optional "api_actor"`

          default: api_actor

        - `api_key_id: string`

        - `ip_address: string`

        - `user_agent: string`

      - `UserActor object`

        - `type: optional "user_actor"`

          default: user_actor

        - `email_address: string`

          format: email

        - `ip_address: string`

        - `user_agent: string`

        - `user_id: string`

      - `UnauthenticatedUserActor object`

        - `type: optional "unauthenticated_user_actor"`

          default: unauthenticated_user_actor

        - `ip_address: string`

        - `user_agent: string`

        - `unauthenticated_email_address: optional string or null`

          format: email

      - `AnthropicActor object`

        - `type: optional "anthropic_actor"`

          default: anthropic_actor

        - `email_address: optional string or null`

          format: email

      - `SystemActor object`

        Automated background processing performed by Anthropic systems, acting
        without a user or customer credential.

        - `type: optional "system_actor"`

          default: system_actor

        - `service: optional string or null`

          Name of the automated process that performed the action, when known.

      - `AgentActor object`

        An agent acting under its own identity rather than a user's.

        - `type: optional "agent_actor"`

          default: agent_actor

        - `agent_id: string`

          The agent's ID, such as "cagt_01HX...".

      - `AdminAPIKeyActor object`

        - `type: optional "admin_api_key_actor"`

          default: admin_api_key_actor

        - `admin_api_key_id: string`

        - `ip_address: string`

        - `user_agent: string`

      - `ServiceAccountActor object`

        - `type: optional "service_account_actor"`

          default: service_account_actor

        - `ip_address: string`

        - `service_account_id: string`

        - `user_agent: string`

      - `ScimDirectorySyncActor object`

        - `type: optional "scim_directory_sync_actor"`

          default: scim_directory_sync_actor

        - `directory_id: string`

        - `workos_event_id: string`

        - `idp_connection_type: optional string or null`

      - `FederatedIdentityActor object`

        A federated external workload authenticated via a verified OIDC token.

        Carries the verified issuer, subject, and audience claims from the
        presented JWT.

        - `type: optional "federated_identity_actor"`

          default: federated_identity_actor

        - `issuer: string`

        - `subject: string`

        - `audience: optional array of string`

        - `ip_address: optional string or null`

        - `user_agent: optional string or null`

      - `FederatedActor object`

        An external identity asserted by a trusted provider — a cloud-provider
        gateway or a customer-registered federation issuer — acting without an
        Anthropic-provisioned account or service account.

        - `type: optional "federated_actor"`

          default: federated_actor

        - `provider: Aws or Azure or Gcp or Oidc`

          - `Aws object`

            Asserting party: the AWS account the organization is bound to.

            - `type: optional "aws"`

              default: aws

            - `account_id: string`

            - `signed_principal: string`

              The AWS-signed ARN of the IAM principal that requested the token.

          - `Azure object`

            Asserting party: the Azure subscription the organization is bound to.

            - `type: optional "azure"`

              default: azure

            - `subscription_id: string`

          - `Gcp object`

            Asserting party: the GCP project the organization is bound to.

            - `type: optional "gcp"`

              default: gcp

            - `project_number: string`

          - `Oidc object`

            Asserting party: a customer-registered OIDC federation issuer.

            - `type: optional "oidc"`

              default: oidc

            - `issuer: optional string or null`

              The federation issuer's URL. Null when the presented credential failed verification.

        - `ip_address: optional string or null`

        - `subject: optional string or null`

          The provider's verified identifier for the caller; its form depends on the provider.

        - `user_agent: optional string or null`

      - `AttestedDeviceActor object`

        An attested mobile device authenticated via Apple App Attest.

        - `type: optional "attested_device_actor"`

          default: attested_device_actor

        - `external_client_id: string`

        - `kid_hash: string`

        - `ip_address: optional string or null`

        - `user_agent: optional string or null`

    - `id: optional string`

      Unique identifier for the activity e.g. 'activity_abcd1234'

    - `created_at: optional string`

      When this activity occurred.

      format: date-time

    - `organization_id: optional string or null`

      Organization ID this activity is associated with

    - `organization_uuid: optional string or null`

      Organization UUID where the activity occurred. Null when the activity is not tied to an organization (for example, login and logout events or calls to the Compliance API).

  - `VerificationPortalAccountUnlinked object`

    An account that had been linked in the Verification Portal was unlinked from the organization.

    - `type: optional "verification_portal_account_unlinked"`

      default: verification_portal_account_unlinked

    - `account_id: string`

      The account that was unlinked: an AWS account ID, a Google Cloud project number, or a user profile ID, e.g. "uprof_01HX...".

    - `account_type: "aws_account" or "google_cloud_project" or "unspecified" or "user_profile"`

      The kind of account that was unlinked (values may be added over time).

      - `"aws_account"`

      - `"google_cloud_project"`

      - `"unspecified"`

      - `"user_profile"`

    - `actor: APIActor or UserActor or UnauthenticatedUserActor or 9 more`

      - `APIActor object`

        - `type: optional "api_actor"`

          default: api_actor

        - `api_key_id: string`

        - `ip_address: string`

        - `user_agent: string`

      - `UserActor object`

        - `type: optional "user_actor"`

          default: user_actor

        - `email_address: string`

          format: email

        - `ip_address: string`

        - `user_agent: string`

        - `user_id: string`

      - `UnauthenticatedUserActor object`

        - `type: optional "unauthenticated_user_actor"`

          default: unauthenticated_user_actor

        - `ip_address: string`

        - `user_agent: string`

        - `unauthenticated_email_address: optional string or null`

          format: email

      - `AnthropicActor object`

        - `type: optional "anthropic_actor"`

          default: anthropic_actor

        - `email_address: optional string or null`

          format: email

      - `SystemActor object`

        Automated background processing performed by Anthropic systems, acting
        without a user or customer credential.

        - `type: optional "system_actor"`

          default: system_actor

        - `service: optional string or null`

          Name of the automated process that performed the action, when known.

      - `AgentActor object`

        An agent acting under its own identity rather than a user's.

        - `type: optional "agent_actor"`

          default: agent_actor

        - `agent_id: string`

          The agent's ID, such as "cagt_01HX...".

      - `AdminAPIKeyActor object`

        - `type: optional "admin_api_key_actor"`

          default: admin_api_key_actor

        - `admin_api_key_id: string`

        - `ip_address: string`

        - `user_agent: string`

      - `ServiceAccountActor object`

        - `type: optional "service_account_actor"`

          default: service_account_actor

        - `ip_address: string`

        - `service_account_id: string`

        - `user_agent: string`

      - `ScimDirectorySyncActor object`

        - `type: optional "scim_directory_sync_actor"`

          default: scim_directory_sync_actor

        - `directory_id: string`

        - `workos_event_id: string`

        - `idp_connection_type: optional string or null`

      - `FederatedIdentityActor object`

        A federated external workload authenticated via a verified OIDC token.

        Carries the verified issuer, subject, and audience claims from the
        presented JWT.

        - `type: optional "federated_identity_actor"`

          default: federated_identity_actor

        - `issuer: string`

        - `subject: string`

        - `audience: optional array of string`

        - `ip_address: optional string or null`

        - `user_agent: optional string or null`

      - `FederatedActor object`

        An external identity asserted by a trusted provider — a cloud-provider
        gateway or a customer-registered federation issuer — acting without an
        Anthropic-provisioned account or service account.

        - `type: optional "federated_actor"`

          default: federated_actor

        - `provider: Aws or Azure or Gcp or Oidc`

          - `Aws object`

            Asserting party: the AWS account the organization is bound to.

            - `type: optional "aws"`

              default: aws

            - `account_id: string`

            - `signed_principal: string`

              The AWS-signed ARN of the IAM principal that requested the token.

          - `Azure object`

            Asserting party: the Azure subscription the organization is bound to.

            - `type: optional "azure"`

              default: azure

            - `subscription_id: string`

          - `Gcp object`

            Asserting party: the GCP project the organization is bound to.

            - `type: optional "gcp"`

              default: gcp

            - `project_number: string`

          - `Oidc object`

            Asserting party: a customer-registered OIDC federation issuer.

            - `type: optional "oidc"`

              default: oidc

            - `issuer: optional string or null`

              The federation issuer's URL. Null when the presented credential failed verification.

        - `ip_address: optional string or null`

        - `subject: optional string or null`

          The provider's verified identifier for the caller; its form depends on the provider.

        - `user_agent: optional string or null`

      - `AttestedDeviceActor object`

        An attested mobile device authenticated via Apple App Attest.

        - `type: optional "attested_device_actor"`

          default: attested_device_actor

        - `external_client_id: string`

        - `kid_hash: string`

        - `ip_address: optional string or null`

        - `user_agent: optional string or null`

    - `id: optional string`

      Unique identifier for the activity e.g. 'activity_abcd1234'

    - `created_at: optional string`

      When this activity occurred.

      format: date-time

    - `organization_id: optional string or null`

      Organization ID this activity is associated with

    - `organization_uuid: optional string or null`

      Organization UUID where the activity occurred. Null when the activity is not tied to an organization (for example, login and logout events or calls to the Compliance API).

  - `VerificationProgramApplicationCreated object`

    An organization applied to a verification program.

    - `type: optional "verification_program_application_created"`

      default: verification_program_application_created

    - `actor: APIActor or UserActor or UnauthenticatedUserActor or 9 more`

      - `APIActor object`

        - `type: optional "api_actor"`

          default: api_actor

        - `api_key_id: string`

        - `ip_address: string`

        - `user_agent: string`

      - `UserActor object`

        - `type: optional "user_actor"`

          default: user_actor

        - `email_address: string`

          format: email

        - `ip_address: string`

        - `user_agent: string`

        - `user_id: string`

      - `UnauthenticatedUserActor object`

        - `type: optional "unauthenticated_user_actor"`

          default: unauthenticated_user_actor

        - `ip_address: string`

        - `user_agent: string`

        - `unauthenticated_email_address: optional string or null`

          format: email

      - `AnthropicActor object`

        - `type: optional "anthropic_actor"`

          default: anthropic_actor

        - `email_address: optional string or null`

          format: email

      - `SystemActor object`

        Automated background processing performed by Anthropic systems, acting
        without a user or customer credential.

        - `type: optional "system_actor"`

          default: system_actor

        - `service: optional string or null`

          Name of the automated process that performed the action, when known.

      - `AgentActor object`

        An agent acting under its own identity rather than a user's.

        - `type: optional "agent_actor"`

          default: agent_actor

        - `agent_id: string`

          The agent's ID, such as "cagt_01HX...".

      - `AdminAPIKeyActor object`

        - `type: optional "admin_api_key_actor"`

          default: admin_api_key_actor

        - `admin_api_key_id: string`

        - `ip_address: string`

        - `user_agent: string`

      - `ServiceAccountActor object`

        - `type: optional "service_account_actor"`

          default: service_account_actor

        - `ip_address: string`

        - `service_account_id: string`

        - `user_agent: string`

      - `ScimDirectorySyncActor object`

        - `type: optional "scim_directory_sync_actor"`

          default: scim_directory_sync_actor

        - `directory_id: string`

        - `workos_event_id: string`

        - `idp_connection_type: optional string or null`

      - `FederatedIdentityActor object`

        A federated external workload authenticated via a verified OIDC token.

        Carries the verified issuer, subject, and audience claims from the
        presented JWT.

        - `type: optional "federated_identity_actor"`

          default: federated_identity_actor

        - `issuer: string`

        - `subject: string`

        - `audience: optional array of string`

        - `ip_address: optional string or null`

        - `user_agent: optional string or null`

      - `FederatedActor object`

        An external identity asserted by a trusted provider — a cloud-provider
        gateway or a customer-registered federation issuer — acting without an
        Anthropic-provisioned account or service account.

        - `type: optional "federated_actor"`

          default: federated_actor

        - `provider: Aws or Azure or Gcp or Oidc`

          - `Aws object`

            Asserting party: the AWS account the organization is bound to.

            - `type: optional "aws"`

              default: aws

            - `account_id: string`

            - `signed_principal: string`

              The AWS-signed ARN of the IAM principal that requested the token.

          - `Azure object`

            Asserting party: the Azure subscription the organization is bound to.

            - `type: optional "azure"`

              default: azure

            - `subscription_id: string`

          - `Gcp object`

            Asserting party: the GCP project the organization is bound to.

            - `type: optional "gcp"`

              default: gcp

            - `project_number: string`

          - `Oidc object`

            Asserting party: a customer-registered OIDC federation issuer.

            - `type: optional "oidc"`

              default: oidc

            - `issuer: optional string or null`

              The federation issuer's URL. Null when the presented credential failed verification.

        - `ip_address: optional string or null`

        - `subject: optional string or null`

          The provider's verified identifier for the caller; its form depends on the provider.

        - `user_agent: optional string or null`

      - `AttestedDeviceActor object`

        An attested mobile device authenticated via Apple App Attest.

        - `type: optional "attested_device_actor"`

          default: attested_device_actor

        - `external_client_id: string`

        - `kid_hash: string`

        - `ip_address: optional string or null`

        - `user_agent: optional string or null`

    - `program_slug: string`

      The verification program the organization applied to.

    - `id: optional string`

      Unique identifier for the activity e.g. 'activity_abcd1234'

    - `created_at: optional string`

      When this activity occurred.

      format: date-time

    - `organization_id: optional string or null`

      Organization ID this activity is associated with

    - `organization_uuid: optional string or null`

      Organization UUID where the activity occurred. Null when the activity is not tied to an organization (for example, login and logout events or calls to the Compliance API).

  - `VerificationProgramRoleInviteSent object`

    A person was invited by email to hold a role in the organization's verification program.

    - `type: optional "verification_program_role_invite_sent"`

      default: verification_program_role_invite_sent

    - `actor: APIActor or UserActor or UnauthenticatedUserActor or 9 more`

      - `APIActor object`

        - `type: optional "api_actor"`

          default: api_actor

        - `api_key_id: string`

        - `ip_address: string`

        - `user_agent: string`

      - `UserActor object`

        - `type: optional "user_actor"`

          default: user_actor

        - `email_address: string`

          format: email

        - `ip_address: string`

        - `user_agent: string`

        - `user_id: string`

      - `UnauthenticatedUserActor object`

        - `type: optional "unauthenticated_user_actor"`

          default: unauthenticated_user_actor

        - `ip_address: string`

        - `user_agent: string`

        - `unauthenticated_email_address: optional string or null`

          format: email

      - `AnthropicActor object`

        - `type: optional "anthropic_actor"`

          default: anthropic_actor

        - `email_address: optional string or null`

          format: email

      - `SystemActor object`

        Automated background processing performed by Anthropic systems, acting
        without a user or customer credential.

        - `type: optional "system_actor"`

          default: system_actor

        - `service: optional string or null`

          Name of the automated process that performed the action, when known.

      - `AgentActor object`

        An agent acting under its own identity rather than a user's.

        - `type: optional "agent_actor"`

          default: agent_actor

        - `agent_id: string`

          The agent's ID, such as "cagt_01HX...".

      - `AdminAPIKeyActor object`

        - `type: optional "admin_api_key_actor"`

          default: admin_api_key_actor

        - `admin_api_key_id: string`

        - `ip_address: string`

        - `user_agent: string`

      - `ServiceAccountActor object`

        - `type: optional "service_account_actor"`

          default: service_account_actor

        - `ip_address: string`

        - `service_account_id: string`

        - `user_agent: string`

      - `ScimDirectorySyncActor object`

        - `type: optional "scim_directory_sync_actor"`

          default: scim_directory_sync_actor

        - `directory_id: string`

        - `workos_event_id: string`

        - `idp_connection_type: optional string or null`

      - `FederatedIdentityActor object`

        A federated external workload authenticated via a verified OIDC token.

        Carries the verified issuer, subject, and audience claims from the
        presented JWT.

        - `type: optional "federated_identity_actor"`

          default: federated_identity_actor

        - `issuer: string`

        - `subject: string`

        - `audience: optional array of string`

        - `ip_address: optional string or null`

        - `user_agent: optional string or null`

      - `FederatedActor object`

        An external identity asserted by a trusted provider — a cloud-provider
        gateway or a customer-registered federation issuer — acting without an
        Anthropic-provisioned account or service account.

        - `type: optional "federated_actor"`

          default: federated_actor

        - `provider: Aws or Azure or Gcp or Oidc`

          - `Aws object`

            Asserting party: the AWS account the organization is bound to.

            - `type: optional "aws"`

              default: aws

            - `account_id: string`

            - `signed_principal: string`

              The AWS-signed ARN of the IAM principal that requested the token.

          - `Azure object`

            Asserting party: the Azure subscription the organization is bound to.

            - `type: optional "azure"`

              default: azure

            - `subscription_id: string`

          - `Gcp object`

            Asserting party: the GCP project the organization is bound to.

            - `type: optional "gcp"`

              default: gcp

            - `project_number: string`

          - `Oidc object`

            Asserting party: a customer-registered OIDC federation issuer.

            - `type: optional "oidc"`

              default: oidc

            - `issuer: optional string or null`

              The federation issuer's URL. Null when the presented credential failed verification.

        - `ip_address: optional string or null`

        - `subject: optional string or null`

          The provider's verified identifier for the caller; its form depends on the provider.

        - `user_agent: optional string or null`

      - `AttestedDeviceActor object`

        An attested mobile device authenticated via Apple App Attest.

        - `type: optional "attested_device_actor"`

          default: attested_device_actor

        - `external_client_id: string`

        - `kid_hash: string`

        - `ip_address: optional string or null`

        - `user_agent: optional string or null`

    - `program_slug: string`

      The verification program the role belongs to.

    - `role: "accountable_officer" or "unspecified"`

      The role the person was invited to hold (values may be added over time): `accountable_officer`.

      - `"accountable_officer"`

      - `"unspecified"`

    - `id: optional string`

      Unique identifier for the activity e.g. 'activity_abcd1234'

    - `created_at: optional string`

      When this activity occurred.

      format: date-time

    - `organization_id: optional string or null`

      Organization ID this activity is associated with

    - `organization_uuid: optional string or null`

      Organization UUID where the activity occurred. Null when the activity is not tied to an organization (for example, login and logout events or calls to the Compliance API).

  - `WorkspaceMemberSpendLimitCreated object`

    A per-member or workspace-default Claude Code spend limit was created.

    - `type: optional "workspace_member_spend_limit_created"`

      default: workspace_member_spend_limit_created

    - `actor: APIActor or UserActor or UnauthenticatedUserActor or 9 more`

      - `APIActor object`

        - `type: optional "api_actor"`

          default: api_actor

        - `api_key_id: string`

        - `ip_address: string`

        - `user_agent: string`

      - `UserActor object`

        - `type: optional "user_actor"`

          default: user_actor

        - `email_address: string`

          format: email

        - `ip_address: string`

        - `user_agent: string`

        - `user_id: string`

      - `UnauthenticatedUserActor object`

        - `type: optional "unauthenticated_user_actor"`

          default: unauthenticated_user_actor

        - `ip_address: string`

        - `user_agent: string`

        - `unauthenticated_email_address: optional string or null`

          format: email

      - `AnthropicActor object`

        - `type: optional "anthropic_actor"`

          default: anthropic_actor

        - `email_address: optional string or null`

          format: email

      - `SystemActor object`

        Automated background processing performed by Anthropic systems, acting
        without a user or customer credential.

        - `type: optional "system_actor"`

          default: system_actor

        - `service: optional string or null`

          Name of the automated process that performed the action, when known.

      - `AgentActor object`

        An agent acting under its own identity rather than a user's.

        - `type: optional "agent_actor"`

          default: agent_actor

        - `agent_id: string`

          The agent's ID, such as "cagt_01HX...".

      - `AdminAPIKeyActor object`

        - `type: optional "admin_api_key_actor"`

          default: admin_api_key_actor

        - `admin_api_key_id: string`

        - `ip_address: string`

        - `user_agent: string`

      - `ServiceAccountActor object`

        - `type: optional "service_account_actor"`

          default: service_account_actor

        - `ip_address: string`

        - `service_account_id: string`

        - `user_agent: string`

      - `ScimDirectorySyncActor object`

        - `type: optional "scim_directory_sync_actor"`

          default: scim_directory_sync_actor

        - `directory_id: string`

        - `workos_event_id: string`

        - `idp_connection_type: optional string or null`

      - `FederatedIdentityActor object`

        A federated external workload authenticated via a verified OIDC token.

        Carries the verified issuer, subject, and audience claims from the
        presented JWT.

        - `type: optional "federated_identity_actor"`

          default: federated_identity_actor

        - `issuer: string`

        - `subject: string`

        - `audience: optional array of string`

        - `ip_address: optional string or null`

        - `user_agent: optional string or null`

      - `FederatedActor object`

        An external identity asserted by a trusted provider — a cloud-provider
        gateway or a customer-registered federation issuer — acting without an
        Anthropic-provisioned account or service account.

        - `type: optional "federated_actor"`

          default: federated_actor

        - `provider: Aws or Azure or Gcp or Oidc`

          - `Aws object`

            Asserting party: the AWS account the organization is bound to.

            - `type: optional "aws"`

              default: aws

            - `account_id: string`

            - `signed_principal: string`

              The AWS-signed ARN of the IAM principal that requested the token.

          - `Azure object`

            Asserting party: the Azure subscription the organization is bound to.

            - `type: optional "azure"`

              default: azure

            - `subscription_id: string`

          - `Gcp object`

            Asserting party: the GCP project the organization is bound to.

            - `type: optional "gcp"`

              default: gcp

            - `project_number: string`

          - `Oidc object`

            Asserting party: a customer-registered OIDC federation issuer.

            - `type: optional "oidc"`

              default: oidc

            - `issuer: optional string or null`

              The federation issuer's URL. Null when the presented credential failed verification.

        - `ip_address: optional string or null`

        - `subject: optional string or null`

          The provider's verified identifier for the caller; its form depends on the provider.

        - `user_agent: optional string or null`

      - `AttestedDeviceActor object`

        An attested mobile device authenticated via Apple App Attest.

        - `type: optional "attested_device_actor"`

          default: attested_device_actor

        - `external_client_id: string`

        - `kid_hash: string`

        - `ip_address: optional string or null`

        - `user_agent: optional string or null`

    - `id: optional string`

      Unique identifier for the activity e.g. 'activity_abcd1234'

    - `account_id: optional string or null`

      Tagged ID of the user (null for workspace-wide default).

    - `created_at: optional string`

      When this activity occurred.

      format: date-time

    - `limit_action: optional string or null`

      The action taken when the limit is reached.

    - `limit_usd: optional number or null`

      The spend limit threshold in USD cents.

    - `organization_id: optional string or null`

      Organization ID this activity is associated with

    - `organization_uuid: optional string or null`

      Organization UUID where the activity occurred. Null when the activity is not tied to an organization (for example, login and logout events or calls to the Compliance API).

    - `workspace_id: optional string or null`

      Tagged ID of the workspace.

  - `WorkspaceMemberSpendLimitDeleted object`

    A per-member or workspace-default Claude Code spend limit was deleted.

    - `type: optional "workspace_member_spend_limit_deleted"`

      default: workspace_member_spend_limit_deleted

    - `actor: APIActor or UserActor or UnauthenticatedUserActor or 9 more`

      - `APIActor object`

        - `type: optional "api_actor"`

          default: api_actor

        - `api_key_id: string`

        - `ip_address: string`

        - `user_agent: string`

      - `UserActor object`

        - `type: optional "user_actor"`

          default: user_actor

        - `email_address: string`

          format: email

        - `ip_address: string`

        - `user_agent: string`

        - `user_id: string`

      - `UnauthenticatedUserActor object`

        - `type: optional "unauthenticated_user_actor"`

          default: unauthenticated_user_actor

        - `ip_address: string`

        - `user_agent: string`

        - `unauthenticated_email_address: optional string or null`

          format: email

      - `AnthropicActor object`

        - `type: optional "anthropic_actor"`

          default: anthropic_actor

        - `email_address: optional string or null`

          format: email

      - `SystemActor object`

        Automated background processing performed by Anthropic systems, acting
        without a user or customer credential.

        - `type: optional "system_actor"`

          default: system_actor

        - `service: optional string or null`

          Name of the automated process that performed the action, when known.

      - `AgentActor object`

        An agent acting under its own identity rather than a user's.

        - `type: optional "agent_actor"`

          default: agent_actor

        - `agent_id: string`

          The agent's ID, such as "cagt_01HX...".

      - `AdminAPIKeyActor object`

        - `type: optional "admin_api_key_actor"`

          default: admin_api_key_actor

        - `admin_api_key_id: string`

        - `ip_address: string`

        - `user_agent: string`

      - `ServiceAccountActor object`

        - `type: optional "service_account_actor"`

          default: service_account_actor

        - `ip_address: string`

        - `service_account_id: string`

        - `user_agent: string`

      - `ScimDirectorySyncActor object`

        - `type: optional "scim_directory_sync_actor"`

          default: scim_directory_sync_actor

        - `directory_id: string`

        - `workos_event_id: string`

        - `idp_connection_type: optional string or null`

      - `FederatedIdentityActor object`

        A federated external workload authenticated via a verified OIDC token.

        Carries the verified issuer, subject, and audience claims from the
        presented JWT.

        - `type: optional "federated_identity_actor"`

          default: federated_identity_actor

        - `issuer: string`

        - `subject: string`

        - `audience: optional array of string`

        - `ip_address: optional string or null`

        - `user_agent: optional string or null`

      - `FederatedActor object`

        An external identity asserted by a trusted provider — a cloud-provider
        gateway or a customer-registered federation issuer — acting without an
        Anthropic-provisioned account or service account.

        - `type: optional "federated_actor"`

          default: federated_actor

        - `provider: Aws or Azure or Gcp or Oidc`

          - `Aws object`

            Asserting party: the AWS account the organization is bound to.

            - `type: optional "aws"`

              default: aws

            - `account_id: string`

            - `signed_principal: string`

              The AWS-signed ARN of the IAM principal that requested the token.

          - `Azure object`

            Asserting party: the Azure subscription the organization is bound to.

            - `type: optional "azure"`

              default: azure

            - `subscription_id: string`

          - `Gcp object`

            Asserting party: the GCP project the organization is bound to.

            - `type: optional "gcp"`

              default: gcp

            - `project_number: string`

          - `Oidc object`

            Asserting party: a customer-registered OIDC federation issuer.

            - `type: optional "oidc"`

              default: oidc

            - `issuer: optional string or null`

              The federation issuer's URL. Null when the presented credential failed verification.

        - `ip_address: optional string or null`

        - `subject: optional string or null`

          The provider's verified identifier for the caller; its form depends on the provider.

        - `user_agent: optional string or null`

      - `AttestedDeviceActor object`

        An attested mobile device authenticated via Apple App Attest.

        - `type: optional "attested_device_actor"`

          default: attested_device_actor

        - `external_client_id: string`

        - `kid_hash: string`

        - `ip_address: optional string or null`

        - `user_agent: optional string or null`

    - `id: optional string`

      Unique identifier for the activity e.g. 'activity_abcd1234'

    - `account_id: optional string or null`

      Tagged ID of the user (null for workspace-wide default).

    - `created_at: optional string`

      When this activity occurred.

      format: date-time

    - `organization_id: optional string or null`

      Organization ID this activity is associated with

    - `organization_uuid: optional string or null`

      Organization UUID where the activity occurred. Null when the activity is not tied to an organization (for example, login and logout events or calls to the Compliance API).

    - `spend_limit_id: optional string or null`

      UUID of the deleted spend limit.

    - `workspace_id: optional string or null`

      Tagged ID of the workspace.

  - `WorkspaceMemberSpendLimitUpdated object`

    A per-member Claude Code spend limit amount was updated.

    - `type: optional "workspace_member_spend_limit_updated"`

      default: workspace_member_spend_limit_updated

    - `actor: APIActor or UserActor or UnauthenticatedUserActor or 9 more`

      - `APIActor object`

        - `type: optional "api_actor"`

          default: api_actor

        - `api_key_id: string`

        - `ip_address: string`

        - `user_agent: string`

      - `UserActor object`

        - `type: optional "user_actor"`

          default: user_actor

        - `email_address: string`

          format: email

        - `ip_address: string`

        - `user_agent: string`

        - `user_id: string`

      - `UnauthenticatedUserActor object`

        - `type: optional "unauthenticated_user_actor"`

          default: unauthenticated_user_actor

        - `ip_address: string`

        - `user_agent: string`

        - `unauthenticated_email_address: optional string or null`

          format: email

      - `AnthropicActor object`

        - `type: optional "anthropic_actor"`

          default: anthropic_actor

        - `email_address: optional string or null`

          format: email

      - `SystemActor object`

        Automated background processing performed by Anthropic systems, acting
        without a user or customer credential.

        - `type: optional "system_actor"`

          default: system_actor

        - `service: optional string or null`

          Name of the automated process that performed the action, when known.

      - `AgentActor object`

        An agent acting under its own identity rather than a user's.

        - `type: optional "agent_actor"`

          default: agent_actor

        - `agent_id: string`

          The agent's ID, such as "cagt_01HX...".

      - `AdminAPIKeyActor object`

        - `type: optional "admin_api_key_actor"`

          default: admin_api_key_actor

        - `admin_api_key_id: string`

        - `ip_address: string`

        - `user_agent: string`

      - `ServiceAccountActor object`

        - `type: optional "service_account_actor"`

          default: service_account_actor

        - `ip_address: string`

        - `service_account_id: string`

        - `user_agent: string`

      - `ScimDirectorySyncActor object`

        - `type: optional "scim_directory_sync_actor"`

          default: scim_directory_sync_actor

        - `directory_id: string`

        - `workos_event_id: string`

        - `idp_connection_type: optional string or null`

      - `FederatedIdentityActor object`

        A federated external workload authenticated via a verified OIDC token.

        Carries the verified issuer, subject, and audience claims from the
        presented JWT.

        - `type: optional "federated_identity_actor"`

          default: federated_identity_actor

        - `issuer: string`

        - `subject: string`

        - `audience: optional array of string`

        - `ip_address: optional string or null`

        - `user_agent: optional string or null`

      - `FederatedActor object`

        An external identity asserted by a trusted provider — a cloud-provider
        gateway or a customer-registered federation issuer — acting without an
        Anthropic-provisioned account or service account.

        - `type: optional "federated_actor"`

          default: federated_actor

        - `provider: Aws or Azure or Gcp or Oidc`

          - `Aws object`

            Asserting party: the AWS account the organization is bound to.

            - `type: optional "aws"`

              default: aws

            - `account_id: string`

            - `signed_principal: string`

              The AWS-signed ARN of the IAM principal that requested the token.

          - `Azure object`

            Asserting party: the Azure subscription the organization is bound to.

            - `type: optional "azure"`

              default: azure

            - `subscription_id: string`

          - `Gcp object`

            Asserting party: the GCP project the organization is bound to.

            - `type: optional "gcp"`

              default: gcp

            - `project_number: string`

          - `Oidc object`

            Asserting party: a customer-registered OIDC federation issuer.

            - `type: optional "oidc"`

              default: oidc

            - `issuer: optional string or null`

              The federation issuer's URL. Null when the presented credential failed verification.

        - `ip_address: optional string or null`

        - `subject: optional string or null`

          The provider's verified identifier for the caller; its form depends on the provider.

        - `user_agent: optional string or null`

      - `AttestedDeviceActor object`

        An attested mobile device authenticated via Apple App Attest.

        - `type: optional "attested_device_actor"`

          default: attested_device_actor

        - `external_client_id: string`

        - `kid_hash: string`

        - `ip_address: optional string or null`

        - `user_agent: optional string or null`

    - `id: optional string`

      Unique identifier for the activity e.g. 'activity_abcd1234'

    - `account_id: optional string or null`

      Tagged ID of the user (null for workspace-wide default).

    - `created_at: optional string`

      When this activity occurred.

      format: date-time

    - `new_limit_usd: optional number or null`

      The new spend limit threshold in USD cents.

    - `organization_id: optional string or null`

      Organization ID this activity is associated with

    - `organization_uuid: optional string or null`

      Organization UUID where the activity occurred. Null when the activity is not tied to an organization (for example, login and logout events or calls to the Compliance API).

    - `spend_limit_id: optional string or null`

      UUID of the spend limit.

    - `workspace_id: optional string or null`

      Tagged ID of the workspace.

  - `WorkspaceSpendLimitAlertEmailsUpdated object`

    Spend limit alert email recipients were updated for a workspace.

    - `type: optional "workspace_spend_limit_alert_emails_updated"`

      default: workspace_spend_limit_alert_emails_updated

    - `actor: APIActor or UserActor or UnauthenticatedUserActor or 9 more`

      - `APIActor object`

        - `type: optional "api_actor"`

          default: api_actor

        - `api_key_id: string`

        - `ip_address: string`

        - `user_agent: string`

      - `UserActor object`

        - `type: optional "user_actor"`

          default: user_actor

        - `email_address: string`

          format: email

        - `ip_address: string`

        - `user_agent: string`

        - `user_id: string`

      - `UnauthenticatedUserActor object`

        - `type: optional "unauthenticated_user_actor"`

          default: unauthenticated_user_actor

        - `ip_address: string`

        - `user_agent: string`

        - `unauthenticated_email_address: optional string or null`

          format: email

      - `AnthropicActor object`

        - `type: optional "anthropic_actor"`

          default: anthropic_actor

        - `email_address: optional string or null`

          format: email

      - `SystemActor object`

        Automated background processing performed by Anthropic systems, acting
        without a user or customer credential.

        - `type: optional "system_actor"`

          default: system_actor

        - `service: optional string or null`

          Name of the automated process that performed the action, when known.

      - `AgentActor object`

        An agent acting under its own identity rather than a user's.

        - `type: optional "agent_actor"`

          default: agent_actor

        - `agent_id: string`

          The agent's ID, such as "cagt_01HX...".

      - `AdminAPIKeyActor object`

        - `type: optional "admin_api_key_actor"`

          default: admin_api_key_actor

        - `admin_api_key_id: string`

        - `ip_address: string`

        - `user_agent: string`

      - `ServiceAccountActor object`

        - `type: optional "service_account_actor"`

          default: service_account_actor

        - `ip_address: string`

        - `service_account_id: string`

        - `user_agent: string`

      - `ScimDirectorySyncActor object`

        - `type: optional "scim_directory_sync_actor"`

          default: scim_directory_sync_actor

        - `directory_id: string`

        - `workos_event_id: string`

        - `idp_connection_type: optional string or null`

      - `FederatedIdentityActor object`

        A federated external workload authenticated via a verified OIDC token.

        Carries the verified issuer, subject, and audience claims from the
        presented JWT.

        - `type: optional "federated_identity_actor"`

          default: federated_identity_actor

        - `issuer: string`

        - `subject: string`

        - `audience: optional array of string`

        - `ip_address: optional string or null`

        - `user_agent: optional string or null`

      - `FederatedActor object`

        An external identity asserted by a trusted provider — a cloud-provider
        gateway or a customer-registered federation issuer — acting without an
        Anthropic-provisioned account or service account.

        - `type: optional "federated_actor"`

          default: federated_actor

        - `provider: Aws or Azure or Gcp or Oidc`

          - `Aws object`

            Asserting party: the AWS account the organization is bound to.

            - `type: optional "aws"`

              default: aws

            - `account_id: string`

            - `signed_principal: string`

              The AWS-signed ARN of the IAM principal that requested the token.

          - `Azure object`

            Asserting party: the Azure subscription the organization is bound to.

            - `type: optional "azure"`

              default: azure

            - `subscription_id: string`

          - `Gcp object`

            Asserting party: the GCP project the organization is bound to.

            - `type: optional "gcp"`

              default: gcp

            - `project_number: string`

          - `Oidc object`

            Asserting party: a customer-registered OIDC federation issuer.

            - `type: optional "oidc"`

              default: oidc

            - `issuer: optional string or null`

              The federation issuer's URL. Null when the presented credential failed verification.

        - `ip_address: optional string or null`

        - `subject: optional string or null`

          The provider's verified identifier for the caller; its form depends on the provider.

        - `user_agent: optional string or null`

      - `AttestedDeviceActor object`

        An attested mobile device authenticated via Apple App Attest.

        - `type: optional "attested_device_actor"`

          default: attested_device_actor

        - `external_client_id: string`

        - `kid_hash: string`

        - `ip_address: optional string or null`

        - `user_agent: optional string or null`

    - `id: optional string`

      Unique identifier for the activity e.g. 'activity_abcd1234'

    - `alert_emails: optional array of string or null`

      Updated list of alert email addresses.

    - `created_at: optional string`

      When this activity occurred.

      format: date-time

    - `organization_id: optional string or null`

      Organization ID this activity is associated with

    - `organization_uuid: optional string or null`

      Organization UUID where the activity occurred. Null when the activity is not tied to an organization (for example, login and logout events or calls to the Compliance API).

    - `workspace_id: optional string or null`

      Tagged ID of the workspace.

  - `WorkspaceSpendLimitCreated object`

    A workspace-level API spend limit was created.

    - `type: optional "workspace_spend_limit_created"`

      default: workspace_spend_limit_created

    - `actor: APIActor or UserActor or UnauthenticatedUserActor or 9 more`

      - `APIActor object`

        - `type: optional "api_actor"`

          default: api_actor

        - `api_key_id: string`

        - `ip_address: string`

        - `user_agent: string`

      - `UserActor object`

        - `type: optional "user_actor"`

          default: user_actor

        - `email_address: string`

          format: email

        - `ip_address: string`

        - `user_agent: string`

        - `user_id: string`

      - `UnauthenticatedUserActor object`

        - `type: optional "unauthenticated_user_actor"`

          default: unauthenticated_user_actor

        - `ip_address: string`

        - `user_agent: string`

        - `unauthenticated_email_address: optional string or null`

          format: email

      - `AnthropicActor object`

        - `type: optional "anthropic_actor"`

          default: anthropic_actor

        - `email_address: optional string or null`

          format: email

      - `SystemActor object`

        Automated background processing performed by Anthropic systems, acting
        without a user or customer credential.

        - `type: optional "system_actor"`

          default: system_actor

        - `service: optional string or null`

          Name of the automated process that performed the action, when known.

      - `AgentActor object`

        An agent acting under its own identity rather than a user's.

        - `type: optional "agent_actor"`

          default: agent_actor

        - `agent_id: string`

          The agent's ID, such as "cagt_01HX...".

      - `AdminAPIKeyActor object`

        - `type: optional "admin_api_key_actor"`

          default: admin_api_key_actor

        - `admin_api_key_id: string`

        - `ip_address: string`

        - `user_agent: string`

      - `ServiceAccountActor object`

        - `type: optional "service_account_actor"`

          default: service_account_actor

        - `ip_address: string`

        - `service_account_id: string`

        - `user_agent: string`

      - `ScimDirectorySyncActor object`

        - `type: optional "scim_directory_sync_actor"`

          default: scim_directory_sync_actor

        - `directory_id: string`

        - `workos_event_id: string`

        - `idp_connection_type: optional string or null`

      - `FederatedIdentityActor object`

        A federated external workload authenticated via a verified OIDC token.

        Carries the verified issuer, subject, and audience claims from the
        presented JWT.

        - `type: optional "federated_identity_actor"`

          default: federated_identity_actor

        - `issuer: string`

        - `subject: string`

        - `audience: optional array of string`

        - `ip_address: optional string or null`

        - `user_agent: optional string or null`

      - `FederatedActor object`

        An external identity asserted by a trusted provider — a cloud-provider
        gateway or a customer-registered federation issuer — acting without an
        Anthropic-provisioned account or service account.

        - `type: optional "federated_actor"`

          default: federated_actor

        - `provider: Aws or Azure or Gcp or Oidc`

          - `Aws object`

            Asserting party: the AWS account the organization is bound to.

            - `type: optional "aws"`

              default: aws

            - `account_id: string`

            - `signed_principal: string`

              The AWS-signed ARN of the IAM principal that requested the token.

          - `Azure object`

            Asserting party: the Azure subscription the organization is bound to.

            - `type: optional "azure"`

              default: azure

            - `subscription_id: string`

          - `Gcp object`

            Asserting party: the GCP project the organization is bound to.

            - `type: optional "gcp"`

              default: gcp

            - `project_number: string`

          - `Oidc object`

            Asserting party: a customer-registered OIDC federation issuer.

            - `type: optional "oidc"`

              default: oidc

            - `issuer: optional string or null`

              The federation issuer's URL. Null when the presented credential failed verification.

        - `ip_address: optional string or null`

        - `subject: optional string or null`

          The provider's verified identifier for the caller; its form depends on the provider.

        - `user_agent: optional string or null`

      - `AttestedDeviceActor object`

        An attested mobile device authenticated via Apple App Attest.

        - `type: optional "attested_device_actor"`

          default: attested_device_actor

        - `external_client_id: string`

        - `kid_hash: string`

        - `ip_address: optional string or null`

        - `user_agent: optional string or null`

    - `id: optional string`

      Unique identifier for the activity e.g. 'activity_abcd1234'

    - `created_at: optional string`

      When this activity occurred.

      format: date-time

    - `limit_action: optional string or null`

      The action taken when the limit is reached (notify_only or notify_and_pause).

    - `limit_usd: optional number or null`

      The spend limit threshold in USD cents.

    - `organization_id: optional string or null`

      Organization ID this activity is associated with

    - `organization_uuid: optional string or null`

      Organization UUID where the activity occurred. Null when the activity is not tied to an organization (for example, login and logout events or calls to the Compliance API).

    - `request_source: optional "admin_api" or "console" or "unspecified" or null`

      Where the change was made: "console" (in the Claude Console) or "admin_api" (through the Admin API).

      - `"admin_api"`

      - `"console"`

      - `"unspecified"`

    - `tagged_spend_limit_id: optional string or null`

      Tagged ID of the spend limit (for example "spl_01..."), as the Admin API returns it.

    - `workspace_id: optional string or null`

      Tagged ID of the workspace.

  - `WorkspaceSpendLimitDeleted object`

    A workspace-level API spend limit was deleted.

    - `type: optional "workspace_spend_limit_deleted"`

      default: workspace_spend_limit_deleted

    - `actor: APIActor or UserActor or UnauthenticatedUserActor or 9 more`

      - `APIActor object`

        - `type: optional "api_actor"`

          default: api_actor

        - `api_key_id: string`

        - `ip_address: string`

        - `user_agent: string`

      - `UserActor object`

        - `type: optional "user_actor"`

          default: user_actor

        - `email_address: string`

          format: email

        - `ip_address: string`

        - `user_agent: string`

        - `user_id: string`

      - `UnauthenticatedUserActor object`

        - `type: optional "unauthenticated_user_actor"`

          default: unauthenticated_user_actor

        - `ip_address: string`

        - `user_agent: string`

        - `unauthenticated_email_address: optional string or null`

          format: email

      - `AnthropicActor object`

        - `type: optional "anthropic_actor"`

          default: anthropic_actor

        - `email_address: optional string or null`

          format: email

      - `SystemActor object`

        Automated background processing performed by Anthropic systems, acting
        without a user or customer credential.

        - `type: optional "system_actor"`

          default: system_actor

        - `service: optional string or null`

          Name of the automated process that performed the action, when known.

      - `AgentActor object`

        An agent acting under its own identity rather than a user's.

        - `type: optional "agent_actor"`

          default: agent_actor

        - `agent_id: string`

          The agent's ID, such as "cagt_01HX...".

      - `AdminAPIKeyActor object`

        - `type: optional "admin_api_key_actor"`

          default: admin_api_key_actor

        - `admin_api_key_id: string`

        - `ip_address: string`

        - `user_agent: string`

      - `ServiceAccountActor object`

        - `type: optional "service_account_actor"`

          default: service_account_actor

        - `ip_address: string`

        - `service_account_id: string`

        - `user_agent: string`

      - `ScimDirectorySyncActor object`

        - `type: optional "scim_directory_sync_actor"`

          default: scim_directory_sync_actor

        - `directory_id: string`

        - `workos_event_id: string`

        - `idp_connection_type: optional string or null`

      - `FederatedIdentityActor object`

        A federated external workload authenticated via a verified OIDC token.

        Carries the verified issuer, subject, and audience claims from the
        presented JWT.

        - `type: optional "federated_identity_actor"`

          default: federated_identity_actor

        - `issuer: string`

        - `subject: string`

        - `audience: optional array of string`

        - `ip_address: optional string or null`

        - `user_agent: optional string or null`

      - `FederatedActor object`

        An external identity asserted by a trusted provider — a cloud-provider
        gateway or a customer-registered federation issuer — acting without an
        Anthropic-provisioned account or service account.

        - `type: optional "federated_actor"`

          default: federated_actor

        - `provider: Aws or Azure or Gcp or Oidc`

          - `Aws object`

            Asserting party: the AWS account the organization is bound to.

            - `type: optional "aws"`

              default: aws

            - `account_id: string`

            - `signed_principal: string`

              The AWS-signed ARN of the IAM principal that requested the token.

          - `Azure object`

            Asserting party: the Azure subscription the organization is bound to.

            - `type: optional "azure"`

              default: azure

            - `subscription_id: string`

          - `Gcp object`

            Asserting party: the GCP project the organization is bound to.

            - `type: optional "gcp"`

              default: gcp

            - `project_number: string`

          - `Oidc object`

            Asserting party: a customer-registered OIDC federation issuer.

            - `type: optional "oidc"`

              default: oidc

            - `issuer: optional string or null`

              The federation issuer's URL. Null when the presented credential failed verification.

        - `ip_address: optional string or null`

        - `subject: optional string or null`

          The provider's verified identifier for the caller; its form depends on the provider.

        - `user_agent: optional string or null`

      - `AttestedDeviceActor object`

        An attested mobile device authenticated via Apple App Attest.

        - `type: optional "attested_device_actor"`

          default: attested_device_actor

        - `external_client_id: string`

        - `kid_hash: string`

        - `ip_address: optional string or null`

        - `user_agent: optional string or null`

    - `id: optional string`

      Unique identifier for the activity e.g. 'activity_abcd1234'

    - `created_at: optional string`

      When this activity occurred.

      format: date-time

    - `organization_id: optional string or null`

      Organization ID this activity is associated with

    - `organization_uuid: optional string or null`

      Organization UUID where the activity occurred. Null when the activity is not tied to an organization (for example, login and logout events or calls to the Compliance API).

    - `request_source: optional "admin_api" or "console" or "unspecified" or null`

      Where the change was made: "console" (in the Claude Console) or "admin_api" (through the Admin API).

      - `"admin_api"`

      - `"console"`

      - `"unspecified"`

    - `spend_limit_id: optional string or null`

      UUID of the deleted spend limit.

    - `tagged_spend_limit_id: optional string or null`

      Tagged ID of the spend limit (for example "spl_01..."), as the Admin API returns it.

    - `workspace_id: optional string or null`

      Tagged ID of the workspace.

  - `WorkspaceSpendLimitUpdated object`

    The amount of a workspace-level API spend limit was changed.

    - `type: optional "workspace_spend_limit_updated"`

      default: workspace_spend_limit_updated

    - `actor: APIActor or UserActor or UnauthenticatedUserActor or 9 more`

      - `APIActor object`

        - `type: optional "api_actor"`

          default: api_actor

        - `api_key_id: string`

        - `ip_address: string`

        - `user_agent: string`

      - `UserActor object`

        - `type: optional "user_actor"`

          default: user_actor

        - `email_address: string`

          format: email

        - `ip_address: string`

        - `user_agent: string`

        - `user_id: string`

      - `UnauthenticatedUserActor object`

        - `type: optional "unauthenticated_user_actor"`

          default: unauthenticated_user_actor

        - `ip_address: string`

        - `user_agent: string`

        - `unauthenticated_email_address: optional string or null`

          format: email

      - `AnthropicActor object`

        - `type: optional "anthropic_actor"`

          default: anthropic_actor

        - `email_address: optional string or null`

          format: email

      - `SystemActor object`

        Automated background processing performed by Anthropic systems, acting
        without a user or customer credential.

        - `type: optional "system_actor"`

          default: system_actor

        - `service: optional string or null`

          Name of the automated process that performed the action, when known.

      - `AgentActor object`

        An agent acting under its own identity rather than a user's.

        - `type: optional "agent_actor"`

          default: agent_actor

        - `agent_id: string`

          The agent's ID, such as "cagt_01HX...".

      - `AdminAPIKeyActor object`

        - `type: optional "admin_api_key_actor"`

          default: admin_api_key_actor

        - `admin_api_key_id: string`

        - `ip_address: string`

        - `user_agent: string`

      - `ServiceAccountActor object`

        - `type: optional "service_account_actor"`

          default: service_account_actor

        - `ip_address: string`

        - `service_account_id: string`

        - `user_agent: string`

      - `ScimDirectorySyncActor object`

        - `type: optional "scim_directory_sync_actor"`

          default: scim_directory_sync_actor

        - `directory_id: string`

        - `workos_event_id: string`

        - `idp_connection_type: optional string or null`

      - `FederatedIdentityActor object`

        A federated external workload authenticated via a verified OIDC token.

        Carries the verified issuer, subject, and audience claims from the
        presented JWT.

        - `type: optional "federated_identity_actor"`

          default: federated_identity_actor

        - `issuer: string`

        - `subject: string`

        - `audience: optional array of string`

        - `ip_address: optional string or null`

        - `user_agent: optional string or null`

      - `FederatedActor object`

        An external identity asserted by a trusted provider — a cloud-provider
        gateway or a customer-registered federation issuer — acting without an
        Anthropic-provisioned account or service account.

        - `type: optional "federated_actor"`

          default: federated_actor

        - `provider: Aws or Azure or Gcp or Oidc`

          - `Aws object`

            Asserting party: the AWS account the organization is bound to.

            - `type: optional "aws"`

              default: aws

            - `account_id: string`

            - `signed_principal: string`

              The AWS-signed ARN of the IAM principal that requested the token.

          - `Azure object`

            Asserting party: the Azure subscription the organization is bound to.

            - `type: optional "azure"`

              default: azure

            - `subscription_id: string`

          - `Gcp object`

            Asserting party: the GCP project the organization is bound to.

            - `type: optional "gcp"`

              default: gcp

            - `project_number: string`

          - `Oidc object`

            Asserting party: a customer-registered OIDC federation issuer.

            - `type: optional "oidc"`

              default: oidc

            - `issuer: optional string or null`

              The federation issuer's URL. Null when the presented credential failed verification.

        - `ip_address: optional string or null`

        - `subject: optional string or null`

          The provider's verified identifier for the caller; its form depends on the provider.

        - `user_agent: optional string or null`

      - `AttestedDeviceActor object`

        An attested mobile device authenticated via Apple App Attest.

        - `type: optional "attested_device_actor"`

          default: attested_device_actor

        - `external_client_id: string`

        - `kid_hash: string`

        - `ip_address: optional string or null`

        - `user_agent: optional string or null`

    - `id: optional string`

      Unique identifier for the activity e.g. 'activity_abcd1234'

    - `created_at: optional string`

      When this activity occurred.

      format: date-time

    - `limit_action: optional string or null`

      The action taken when the limit is reached (notify_only or notify_and_pause).

    - `limit_usd: optional number or null`

      The spend limit threshold in USD cents after the change.

    - `organization_id: optional string or null`

      Organization ID this activity is associated with

    - `organization_uuid: optional string or null`

      Organization UUID where the activity occurred. Null when the activity is not tied to an organization (for example, login and logout events or calls to the Compliance API).

    - `previous_limit_usd: optional number or null`

      The spend limit threshold in USD cents before the change.

    - `request_source: optional "admin_api" or "console" or "unspecified" or null`

      Where the change was made: "console" (in the Claude Console) or "admin_api" (through the Admin API).

      - `"admin_api"`

      - `"console"`

      - `"unspecified"`

    - `tagged_spend_limit_id: optional string or null`

      Tagged ID of the spend limit (for example "spl_01..."), as the Admin API returns it.

    - `workspace_id: optional string or null`

      Tagged ID of the workspace.