---
title: Apps
url: https://platform.claude.com/docs/en/api/compliance/apps
---

# Apps

## Apps › Chats

### List chats

**GET** `/v1/compliance/apps/chats`

Lists chat metadata with filtering capabilities for targeted
compliance review. Results are sorted chronologically (time ascending)
by the `order_by` key, with ties broken by id.

Incremental polling with `order_by=updated_at` returns a chat again
after it receives a new message, is moved into or out of a project, or
is deleted in claude.ai. A chat is not guaranteed to be returned again
after other edits, such as a rename.

**Deprecation notice:** Combining `user_ids[]` with any `updated_at.*`
filter is deprecated and will be rejected with HTTP 400 after
2026-09-22. For incremental polling by update time, omit `user_ids[]`
and set `order_by=updated_at` with `after_id` cursor pagination —
this returns the same chats across the whole organization in a single
request stream. For per-user listing, use `created_at.*` filters (or
no time filter) with the default `order_by`. `user_ids[]` with
`order_by=updated_at` is already rejected.

#### Query parameters

- `after_id: optional string`

  Pagination cursor for retrieving the next page of results. To paginate, pass the `last_id` value from the most recent response. Clients should treat this value as an opaque string and not attempt to parse or interpret its contents, as the format may change without notice.

- `before_id: optional string`

  Pagination cursor for retrieving the previous page of results. To paginate, pass the `first_id` value from the most recent response. Clients should treat this value as an opaque string and not attempt to parse or interpret its contents, as the format may change without notice.

- `created_at: optional object`

  - `gt: optional string`

    Filter chats created after this time (RFC 3339 format)

    format: date-time

  - `gte: optional string`

    Filter chats created at or after this time (RFC 3339 format)

    format: date-time

  - `lt: optional string`

    Filter chats created before this time (RFC 3339 format)

    format: date-time

  - `lte: optional string`

    Filter chats created at or before this time (RFC 3339 format)

    format: date-time

- `limit: optional number`

  Maximum results (default: 100, max: 1000)

  default: 100, minimum: 1, maximum: 1000

- `order_by: optional "created_at" or "updated_at"`

  Sort key for results. `created_at` (default) sorts by chat creation time. `updated_at` sorts by last update time and is only supported for org-wide queries (omit user_ids[]). For org-wide queries, any time filter must match the sort key: `created_at.*` filters require `order_by=created_at`, and `updated_at.*` filters require `order_by=updated_at`.

  default: created_at

  - `"created_at"`

  - `"updated_at"`

- `"organization_ids[]": optional array of string`

  Filter by organization IDs (accepts `org_...` or organization UUID). Enumerate IDs via `GET /v1/compliance/organizations`.

- `"project_ids[]": optional array of string`

  Filter by project IDs. Enumerate IDs via `GET /v1/compliance/apps/projects`. A project whose `is_coordinated` is true holds no chats, so its ID adds none. Requires user_ids[]; not supported for org-wide queries.

- `updated_at: optional object`

  - `gt: optional string`

    Filter chats updated after this time (RFC 3339 format). Combining updated_at filters with `user_ids[]` is deprecated and will be rejected after 2026-09-22; for updated_at-windowed polling, omit `user_ids[]` and use `order_by=updated_at` with `after_id` pagination.

    format: date-time

  - `gte: optional string`

    Filter chats updated at or after this time (RFC 3339 format). Combining updated_at filters with `user_ids[]` is deprecated and will be rejected after 2026-09-22; for updated_at-windowed polling, omit `user_ids[]` and use `order_by=updated_at` with `after_id` pagination.

    format: date-time

  - `lt: optional string`

    Filter chats updated before this time (RFC 3339 format). Combining updated_at filters with `user_ids[]` is deprecated and will be rejected after 2026-09-22; for updated_at-windowed polling, omit `user_ids[]` and use `order_by=updated_at` with `after_id` pagination.

    format: date-time

  - `lte: optional string`

    Filter chats updated at or before this time (RFC 3339 format). Combining updated_at filters with `user_ids[]` is deprecated and will be rejected after 2026-09-22; for updated_at-windowed polling, omit `user_ids[]` and use `order_by=updated_at` with `after_id` pagination.

    format: date-time

- `"user_ids[]": optional array of string`

  Filter to chats created by specific users (max 10 per request). Omit for an org-wide query. Enumerate IDs via `GET /v1/compliance/organizations/{org_uuid}/users`. Deprecated combination: passing `user_ids[]` together with any `updated_at.*` filter is deprecated and will be rejected after 2026-09-22. For `updated_at`-windowed polling, omit `user_ids[]` and use `order_by=updated_at` with `after_id` pagination.

  maxItems: 10

#### Headers

- `"anthropic-version": string`

  The version of the Claude API to use. Send an available version on every request. A request that sends any other value, including an empty one, returns a 400 error. This endpoint treats a request that omits this header as version `2023-06-01`; some other Compliance API endpoints return a 400 error instead.

  See [API versions](https://platform.claude.com/docs/en/api/versioning?sdk=http) for the available versions.

- `"x-api-key": optional string`

#### Returns

- `data: array of object`

  List of chat metadata sorted chronologically by the request's `order_by` key (default `created_at`), tie break by id. A page can hold fewer than `limit` chats, even none, while `has_more` is true.

  - `id: string`

    Chat ID

  - `created_at: string`

    Creation timestamp

    format: date-time

  - `deleted_at: string or null`

    Deletion timestamp if deleted

    format: date-time

  - `href: string`

    URL to view this chat in claude.ai

  - `model: string or null`

    Model selected for this chat (e.g. 'claude-opus-5'). May be null for legacy chats that never had a model recorded.

  - `name: string`

    Chat name. Empty when `deleted_at` is set.

  - `organization_uuid: string`

    Organization UUID this chat belongs to

  - `project_id: string or null`

    Project ID this chat belongs to

  - `tags: map[string]`

    The tags set on the chat itself, as each tag key's text mapped to its value's text. A project's tags aren't included. Empty when the chat has no tags, when `deleted_at` is set, while the chat is in a project, or when its tags aren't served, so empty doesn't always mean that the chat has none.

  - `updated_at: string`

    Last update timestamp. Updated when the chat receives a new message, is moved into or out of a project, or is deleted in claude.ai. Other edits, such as renaming the chat, are not guaranteed to change it.

    format: date-time

  - `user: object or null`

    The user who created the chat. Null when the API key is restricted to one organization and the creator is no longer a member of it.

    - `id: string`

      User identifier

    - `email_address: string`

      User's email address

  - `organization_id: string`

    **Deprecated**

    Organization ID this chat belongs to

- `first_id: string or null`

  Opaque pagination cursor for the start of the current result set. Pass as `before_id` on the next request to page backwards. Backward pagination is only supported for per-user queries (`user_ids[]` set); org-wide queries do not accept `before_id`. Clients should treat this value as an opaque string and not attempt to parse or interpret its contents, as the format may change without notice. Set whenever `has_more` is true, even on an empty page.

- `has_more: boolean`

  Whether more records may exist beyond the current result set

- `last_id: string or null`

  Opaque pagination cursor for the end of the current result set. Pass as `after_id` on the next request to page forwards. Clients should treat this value as an opaque string and not attempt to parse or interpret its contents, as the format may change without notice. Set whenever `has_more` is true, even on an empty page.

#### Example

```bash
curl https://api.anthropic.com/v1/compliance/apps/chats \
    -H 'anthropic-version: 2026-10-21' \
    -H "Authorization: Bearer $ANTHROPIC_COMPLIANCE_API_KEY"
```

##### Response (200)

```json
{
  "data": [
    {
      "id": "claude_chat_abc123",
      "name": "Product Requirements Discussion",
      "created_at": "2025-06-07T08:09:10Z",
      "updated_at": "2025-06-07T09:10:11Z",
      "organization_id": "org_abc123",
      "organization_uuid": "abcdef01-2345-6789-abcd-ef0123456789",
      "project_id": "claude_proj_xyz789",
      "model": "claude-opus-5",
      "user": {
        "id": "user_xyz456",
        "email_address": "user@example.com"
      },
      "tags": {},
      "href": "https://claude.ai/chat/abcdef01-2345-6789-abcd-ef0123456789"
    }
  ],
  "has_more": false,
  "first_id": "eyJrIjogImNyZWF0ZWRfYXQiLCAidCI6ICIyMDI1LTA2LTA3VDA4OjA5OjEwKzAwOjAwIiwgImlkIjogImFiY2RlZjAxLTIzNDUtNjc4OS1hYmNkLWVmMDEyMzQ1Njc4OSJ9",
  "last_id": "eyJrIjogImNyZWF0ZWRfYXQiLCAidCI6ICIyMDI1LTA2LTA3VDA4OjA5OjEwKzAwOjAwIiwgImlkIjogImFiY2RlZjAxLTIzNDUtNjc4OS1hYmNkLWVmMDEyMzQ1Njc4OSJ9"
}
```

### Delete chat

**DELETE** `/v1/compliance/apps/chats/{claude_chat_id}`

Permanently deletes a chat and all associated messages and
files. This is a destructive operation that cannot be undone.

A chat's remote sessions are deleted first. If that deletion cannot be
confirmed, the request returns a 503 with error code
`chat_delete_remote_sessions_unconfirmed` and leaves the chat unchanged.
You can retry the request.

#### Path parameters

- `claude_chat_id: string`

  The chat ID (tagged ID, e.g., claude_chat_abc123)

#### Headers

- `"anthropic-version": string`

  The version of the Claude API to use. Send an available version on every request. A request that sends any other value, including an empty one, returns a 400 error. This endpoint treats a request that omits this header as version `2023-06-01`; some other Compliance API endpoints return a 400 error instead.

  See [API versions](https://platform.claude.com/docs/en/api/versioning?sdk=http) for the available versions.

- `"x-api-key": optional string`

#### Returns

- `type: optional "claude_chat_deleted"`

  Constant string confirming deletion

  default: claude_chat_deleted

- `claude_chat_id: string`

  The ID of the Claude chat that was deleted

- `id: string`

  **Deprecated**: Use `claude_chat_id` instead; `id` always has the same value.

  Use `claude_chat_id` instead; it has the same value.

#### Example

```bash
curl https://api.anthropic.com/v1/compliance/apps/chats/$CLAUDE_CHAT_ID \
    -X DELETE \
    -H 'anthropic-version: 2026-10-21' \
    -H "Authorization: Bearer $ANTHROPIC_COMPLIANCE_API_KEY"
```

##### Response (200)

```json
{
  "claude_chat_id": "claude_chat_abc123",
  "id": "claude_chat_abc123",
  "type": "claude_chat_deleted"
}
```

## Apps › Chats › Messages

### Get chat messages

**GET** `/v1/compliance/apps/chats/{claude_chat_id}/messages`

Retrieves message history and file metadata for a specific chat.

#### Path parameters

- `claude_chat_id: string`

  The chat ID (tagged ID, e.g., claude_chat_abc123)

#### Query parameters

- `after_id: optional string`

  Pagination cursor for retrieving the next page of results. To paginate, pass the `last_id` value from the most recent response. Clients should treat this value as an opaque string and not attempt to parse or interpret its contents, as the format may change without notice.

- `before_id: optional string`

  Pagination cursor for retrieving the previous page of results. To paginate, pass the `first_id` value from the most recent response. Clients should treat this value as an opaque string and not attempt to parse or interpret its contents, as the format may change without notice.

- `created_at: optional object`

  - `gt: optional string`

    Filter messages created after this time (RFC 3339 format)

    format: date-time

  - `gte: optional string`

    Filter messages created at or after this time (RFC 3339 format)

    format: date-time

  - `lt: optional string`

    Filter messages created before this time (RFC 3339 format)

    format: date-time

  - `lte: optional string`

    Filter messages created at or before this time (RFC 3339 format)

    format: date-time

- `limit: optional number`

  Maximum results (max: 1000). When omitted, the full result set is returned in one response.

  minimum: 1, maximum: 1000

- `order: optional "asc" or "desc"`

  Sort direction for messages within the response. `asc` (the default) returns oldest-first; `desc` returns newest-first.

  default: asc

  - `"asc"`

  - `"desc"`

- `tool_result_max_chars: optional number`

  Maximum characters returned per tool-result text item. Items longer than this are shortened and the block's `truncated` field is set. Pass -1 to disable the limit.

  default: 10000, minimum: -1

- `tool_use_input_max_chars: optional number`

  Maximum characters of JSON-encoded tool input returned per tool_use block. Inputs longer than this are shortened and the block's `truncated` field is set. Pass -1 to disable the limit.

  default: 10000, minimum: -1

- `updated_at: optional object`

  - `gt: optional string`

    Filter messages updated after this time (RFC 3339 format)

    format: date-time

  - `gte: optional string`

    Filter messages updated at or after this time (RFC 3339 format)

    format: date-time

  - `lt: optional string`

    Filter messages updated before this time (RFC 3339 format)

    format: date-time

  - `lte: optional string`

    Filter messages updated at or before this time (RFC 3339 format)

    format: date-time

#### Headers

- `"anthropic-version": string`

  The version of the Claude API to use. Send an available version on every request. A request that sends any other value, including an empty one, returns a 400 error. This endpoint treats a request that omits this header as version `2023-06-01`; some other Compliance API endpoints return a 400 error instead.

  See [API versions](https://platform.claude.com/docs/en/api/versioning?sdk=http) for the available versions.

- `"x-api-key": optional string`

#### Returns

- `id: string`

  Chat ID

- `chat_messages: array of object`

  Array of chat messages in order of created_at

  - `id: string`

    Unique identifier for the message e.g. 'claude_chat_msg_abcd1234'

  - `artifacts: array of object or null`

    Versioned documents generated or updated by the assistant in this message. Download via `GET /v1/compliance/apps/artifacts/{artifact_version_id}/content`.

    - `id: string`

      Artifact ID e.g. 'claude_artifact_abc123'

    - `artifact_type: string or null`

      MIME-like artifact type e.g. 'application/vnd.ant.code'

    - `title: string or null`

      Artifact title

    - `version_id: string`

      Artifact version ID e.g. 'claude_artifact_version_abc123'

  - `content: array of Text or ToolUse or ToolResult`

    Content blocks within the message

    - `Text object`

      Text content block.

      - `type: "text"`

        default: text

      - `added_as_context: boolean`

        True when this text block was added to a human message as context for the assistant: the user did not type it in the message box. The wording of the app's own notes for the assistant is not exported: such a block has an empty `text`. Other added text is exported and can include content that the user or their app chose. False does not mean that the user typed the text. Always false on the last text block of a message, on assistant messages, and on messages sent before 2026-10-09, whose notes are exported in full.

        default: false

      - `text: string`

        Text content from human or assistant

      - `thinking_redacted: boolean`

        True when content enclosed in the assistant's internal-reasoning tags (or the tag markup itself) was removed from `text` during export. Removal never occurs with this field false. Always false on human messages.

        default: false

      - `truncated: boolean`

        True when `text` was shortened by the server's fixed per-string bound (1 MiB). Always false on chat text blocks.

        default: false

    - `ToolUse object`

      Tool invocation requested by the assistant.

      - `type: "tool_use"`

        default: tool_use

      - `id: string or null`

        Tool-use ID, e.g. 'toolu_01AbC...'

      - `input: string`

        Arguments passed to the tool, as a JSON-encoded string. May be shortened — see the `truncated` field

      - `integration_name: string or null`

        Name of the integration that provides this tool, when applicable

      - `mcp_server_url: string or null`

        Base URL (scheme, host, and path only) of the MCP server that provides this tool, when applicable

      - `name: string`

        Name of the tool invoked

      - `truncated: boolean`

        True when `input` was shortened. Pass the endpoint's tool-use input max parameter as -1 to request full content, subject to any server-side maximum the endpoint enforces.

        default: false

    - `ToolResult object`

      Result returned by a tool invocation.

      - `type: "tool_result"`

        default: tool_result

      - `content: array of object`

        Text content returned by the tool. Generated files are surfaced via the message's `generated_files` list; other non-text item types (including images and links) are omitted.

        - `type: "text"`

          default: text

        - `text: string`

          Text returned by the tool

      - `integration_name: string or null`

        Name of the integration that provides this tool, when applicable

      - `is_error: boolean`

        True when the tool reported an error

      - `mcp_server_url: string or null`

        Base URL (scheme, host, and path only) of the MCP server that provides this tool, when applicable

      - `name: string`

        Name of the tool that produced this result

      - `tool_use_id: string or null`

        ID of the tool_use block this result responds to

      - `truncated: boolean`

        True when one or more text items in `content` were shortened. Pass the endpoint's tool-result max parameter as -1 to request full content, subject to any server-side maximum the endpoint enforces.

        default: false

  - `created_at: string`

    Message creation timestamp - For human: when they sent the message, For assistant: when it completed the last content block

    format: date-time

  - `files: array of object or null`

    Binary file attachments uploaded by the user. Download via `GET /v1/compliance/apps/chats/files/{claude_file_id}/content`.

    - `id: string`

      File ID

    - `created_at: string`

      File creation timestamp

      format: date-time

    - `filename: string`

      Display name of the file

    - `md5: string or null`

      Lowercase hex MD5 of the file's preferred downloadable variant, as recorded at upload time. Null when no stored hash is available.

    - `mime_type: string or null`

      MIME type of the file's preferred downloadable variant (e.g. 'application/pdf')

    - `purview_sensitivity_labels: Found or NotApplicable or Unreadable or NotChecked or null`

      The Microsoft Purview sensitivity labels that the file had when it was uploaded. Null when no answer is available, for example because Anthropic had not enabled this field for the organization when the file was uploaded, and always for a project file. Only `found` with an empty `labels` means that the file had no label. `found` alone does not mean that the file had one, so a rule that looks for labeled files must test the entries of `labels` and not only `type`. Treat a `type` that you do not recognize as an answer that is not known. The values come from unsigned text inside the file, so they are a signal to alert on and not proof of how the file is classified.

      - `Found object`

        The file's labels were read. If `labels` is empty, every place where a file of this type can store a label was read, and the file has no label other than ones marked disabled or removed.

        - `type: optional "found"`

          default: found

        - `labels: optional array of object`

          The labels that the file applies, in no particular order: at most 16, and no two with the same `label_id` and `entra_tenant_id`. If there is at least one, others may exist, because part of the file could not be read, the file names more than 16, or an ID in it is not a GUID.

          - `label_id: string`

            ID of the label in Microsoft Purview, a lowercase GUID.

          - `entra_tenant_id: optional string or null`

            Directory (tenant) ID of the Microsoft Entra tenant that the label belongs to, a lowercase GUID. Null or absent when the file does not name exactly one tenant for the label, or names something that is not a GUID.

          - `has_protection: optional boolean or null`

            Whether the file says that the label encrypts it. Null or absent when the file does not say.

          - `label_name: optional string or null`

            The name that the file gives the label, at most 256 characters. Returned only in file metadata and on the files of chat messages, not in the Activity Feed. It can differ from the label's display name in Microsoft Purview, so use `label_id` to look that up. Null or absent when no name was recorded, for example because the file stores no usable name or was uploaded before Anthropic began recording names.

          - `set_at: optional string or null`

            When the file says the label was applied, in UTC and whole seconds. Null or absent when it gives no time that can be read.

            format: date-time

      - `NotApplicable object`

        Labels are not read from files of this type, whether or not such a file could hold one.

        - `type: optional "not_applicable"`

          default: not_applicable

      - `Unreadable object`

        No label could be read because of the file itself, for example because it is damaged or in an older Office format such as .doc.

        - `type: optional "unreadable"`

          default: unreadable

      - `NotChecked object`

        The read was not made or not completed for a reason that has nothing to do with the file's content, such as a timeout.

        - `type: optional "not_checked"`

          default: not_checked

    - `size_bytes: number or null`

      Size in bytes of the file's preferred downloadable variant, if known. Null for older files uploaded before size was recorded.

  - `generated_files: array of object or null`

    Downloadable files the assistant created via tool use (e.g. PDF, spreadsheet, slide deck). Distinct from `files`, which are uploads attached to the message. Download via `GET /v1/compliance/apps/chats/generated-files/{claude_gen_file_id}/content`.

    - `id: string`

      Generated-file id, e.g. 'claude_gen_file_abc123'. Treat the whole id as an opaque string; the encoding may change without notice.

    - `filename: string`

      Display name of the generated file

    - `md5: string or null`

      Lowercase hex MD5 of the generated file, when available. Null when no stored hash is available.

    - `mime_type: string or null`

      MIME type of the file, when known

    - `size_bytes: number or null`

      Size in bytes of the generated file, when available. Null when the file has expired or size is not recorded.

  - `role: "assistant" or "user"`

    Message sender (user or assistant)

    - `"assistant"`

    - `"user"`

- `created_at: string`

  Creation timestamp

  format: date-time

- `deleted_at: string or null`

  Deletion timestamp if deleted

  format: date-time

- `first_id: string or null`

  Opaque pagination cursor for the first message in the current result set. Pass as `before_id` on the next request to page backwards. Clients should treat this value as an opaque string and not attempt to parse or interpret its contents, as the format may change without notice.

- `has_more: boolean`

  Whether more chat messages exist beyond the current result set. Use `last_id` as `after_id` in a follow-up request to page forward.

  default: false

- `href: string`

  URL to view this chat in claude.ai

- `last_id: string or null`

  Opaque pagination cursor for the last message in the current result set. Pass as `after_id` on the next request to page forwards. Clients should treat this value as an opaque string and not attempt to parse or interpret its contents, as the format may change without notice.

- `model: string or null`

  Model selected for this chat (e.g. 'claude-opus-5'). May be null for legacy chats that never had a model recorded.

- `name: string`

  Chat name. Empty when `deleted_at` is set.

- `organization_uuid: string`

  Organization UUID this chat belongs to

- `project_id: string or null`

  Project ID this chat belongs to

- `tags: map[string]`

  The tags set on the chat itself, as each tag key's text mapped to its value's text. A project's tags aren't included. Empty when the chat has no tags, when `deleted_at` is set, while the chat is in a project, or when its tags aren't served, so empty doesn't always mean that the chat has none.

- `updated_at: string`

  Last update timestamp. Updated when the chat receives a new message, is moved into or out of a project, or is deleted in claude.ai. Other edits, such as renaming the chat, are not guaranteed to change it.

  format: date-time

- `user: object or null`

  The user who created the chat. Null when the API key is restricted to one organization and the creator is no longer a member of it.

  - `id: string`

    User identifier

  - `email_address: string`

    User's email address

- `organization_id: string`

  **Deprecated**

  Organization ID this chat belongs to

#### Example

```bash
curl https://api.anthropic.com/v1/compliance/apps/chats/$CLAUDE_CHAT_ID/messages \
    -H 'anthropic-version: 2026-10-21' \
    -H "Authorization: Bearer $ANTHROPIC_COMPLIANCE_API_KEY"
```

##### Response (200)

```json
{
  "id": "claude_chat_abc123",
  "name": "Product Requirements Discussion",
  "created_at": "2025-06-07T08:09:10Z",
  "updated_at": "2025-06-07T08:10:05Z",
  "organization_id": "org_abc123",
  "organization_uuid": "abcdef01-2345-6789-abcd-ef0123456789",
  "project_id": "claude_proj_xyz789",
  "model": "claude-opus-5",
  "user": {
    "id": "user_xyz456",
    "email_address": "user@example.com"
  },
  "tags": {},
  "href": "https://claude.ai/chat/abcdef01-2345-6789-abcd-ef0123456789",
  "chat_messages": [
    {
      "id": "claude_chat_msg_abc123",
      "role": "user",
      "created_at": "2025-06-07T08:09:10Z",
      "content": [
        {
          "type": "text",
          "text": "Can you help me draft requirements for our new dashboard feature?",
          "truncated": false,
          "thinking_redacted": false,
          "added_as_context": false
        }
      ],
      "files": [
        {
          "id": "claude_file_xyz789",
          "filename": "dashboard_mockup_v1.pdf",
          "mime_type": "application/pdf",
          "size_bytes": 12345,
          "md5": "5d41402abc4b2a76b9719d911017c592",
          "created_at": "2025-06-07T08:09:10Z"
        }
      ]
    },
    {
      "id": "claude_chat_msg_def456",
      "role": "assistant",
      "created_at": "2025-06-07T08:09:11Z",
      "content": [
        {
          "type": "text",
          "text": "I'd be happy to help you draft requirements for your dashboard feature...",
          "truncated": false,
          "thinking_redacted": false,
          "added_as_context": false
        }
      ],
      "artifacts": [
        {
          "id": "claude_artifact_abc123",
          "version_id": "claude_artifact_version_xyz789",
          "title": "Dashboard Requirements Draft",
          "artifact_type": "text/markdown"
        }
      ]
    },
    {
      "id": "claude_chat_msg_ghi789",
      "role": "user",
      "created_at": "2025-06-07T08:10:00Z",
      "content": [
        {
          "type": "text",
          "text": "Are there any open support tickets about the dashboard?",
          "truncated": false,
          "thinking_redacted": false,
          "added_as_context": false
        }
      ]
    },
    {
      "id": "claude_chat_msg_jkl012",
      "role": "assistant",
      "created_at": "2025-06-07T08:10:05Z",
      "content": [
        {
          "type": "tool_use",
          "id": "toolu_01Abc",
          "name": "search_tickets",
          "input": "{\"query\":\"dashboard\",\"status\":\"open\"}",
          "truncated": false,
          "integration_name": "Example Integration",
          "mcp_server_url": "https://mcp.example.com"
        },
        {
          "type": "tool_result",
          "tool_use_id": "toolu_01Abc",
          "name": "search_tickets",
          "is_error": false,
          "integration_name": "Example Integration",
          "mcp_server_url": "https://mcp.example.com",
          "content": [
            {
              "type": "text",
              "text": "2 open tickets: #1042 Dashboard loads slowly; #1057 Export button missing"
            }
          ],
          "truncated": false
        },
        {
          "type": "text",
          "text": "There are two open tickets: one about slow loading and one about a missing export button.",
          "truncated": false,
          "thinking_redacted": false,
          "added_as_context": false
        }
      ]
    }
  ],
  "has_more": false,
  "first_id": "eyJtc2dfdXVpZCI6ICIwZjcwYjA2Ni0uLi4ifQ==",
  "last_id": "eyJtc2dfdXVpZCI6ICI3YzFlOWQ0Yi0uLi4ifQ=="
}
```

## Apps › Chats › Files

### Get file metadata

**GET** `/v1/compliance/apps/chats/files/{claude_file_id}`

Retrieves metadata for a file referenced in chat messages, without
downloading the file content. Use the sibling `/content` endpoint to
download the bytes.

#### Path parameters

- `claude_file_id: string`

  The file ID (tagged ID, e.g., claude_file_abc123). Also use this endpoint for the id of any `project_file` that a project's attachments endpoint returns.

#### Headers

- `"anthropic-version": string`

  The version of the Claude API to use. Send an available version on every request. A request that sends any other value, including an empty one, returns a 400 error. This endpoint treats a request that omits this header as version `2023-06-01`; some other Compliance API endpoints return a 400 error instead.

  See [API versions](https://platform.claude.com/docs/en/api/versioning?sdk=http) for the available versions.

- `"x-api-key": optional string`

#### Returns

- `id: string`

  File ID

- `claude_chat_ids: array of string`

  Chats this file is attached to. A file can be referenced by messages across multiple chats.

- `created_at: string`

  File creation timestamp

  format: date-time

- `filename: string or null`

  Display name of the file, if set

- `md5: string or null`

  Lowercase hex MD5 of the file's preferred downloadable variant, as recorded at upload time. Null when no stored hash is available. The sibling `/content` endpoint also sets a `Content-MD5` header (base64 per RFC 1864) computed over the exact served bytes; when the two disagree, the header is authoritative.

- `message_ids: array of string`

  Chat message IDs this file is attached to. A file can be referenced by multiple messages.

- `mime_type: string or null`

  MIME type of the file's preferred downloadable variant (e.g. 'application/pdf'). May be null for files with no downloadable content (e.g. code-interpreter outputs).

- `purview_sensitivity_labels: Found or NotApplicable or Unreadable or NotChecked or null`

  The Microsoft Purview sensitivity labels that the file had when it was uploaded. Null when no answer is available, for example because Anthropic had not enabled this field for the organization when the file was uploaded, and always for a project file. Only `found` with an empty `labels` means that the file had no label. `found` alone does not mean that the file had one, so a rule that looks for labeled files must test the entries of `labels` and not only `type`. Treat a `type` that you do not recognize as an answer that is not known. The values come from unsigned text inside the file, so they are a signal to alert on and not proof of how the file is classified.

  - `Found object`

    The file's labels were read. If `labels` is empty, every place where a file of this type can store a label was read, and the file has no label other than ones marked disabled or removed.

    - `type: optional "found"`

      default: found

    - `labels: optional array of object`

      The labels that the file applies, in no particular order: at most 16, and no two with the same `label_id` and `entra_tenant_id`. If there is at least one, others may exist, because part of the file could not be read, the file names more than 16, or an ID in it is not a GUID.

      - `label_id: string`

        ID of the label in Microsoft Purview, a lowercase GUID.

      - `entra_tenant_id: optional string or null`

        Directory (tenant) ID of the Microsoft Entra tenant that the label belongs to, a lowercase GUID. Null or absent when the file does not name exactly one tenant for the label, or names something that is not a GUID.

      - `has_protection: optional boolean or null`

        Whether the file says that the label encrypts it. Null or absent when the file does not say.

      - `label_name: optional string or null`

        The name that the file gives the label, at most 256 characters. Returned only in file metadata and on the files of chat messages, not in the Activity Feed. It can differ from the label's display name in Microsoft Purview, so use `label_id` to look that up. Null or absent when no name was recorded, for example because the file stores no usable name or was uploaded before Anthropic began recording names.

      - `set_at: optional string or null`

        When the file says the label was applied, in UTC and whole seconds. Null or absent when it gives no time that can be read.

        format: date-time

  - `NotApplicable object`

    Labels are not read from files of this type, whether or not such a file could hold one.

    - `type: optional "not_applicable"`

      default: not_applicable

  - `Unreadable object`

    No label could be read because of the file itself, for example because it is damaged or in an older Office format such as .doc.

    - `type: optional "unreadable"`

      default: unreadable

  - `NotChecked object`

    The read was not made or not completed for a reason that has nothing to do with the file's content, such as a timeout.

    - `type: optional "not_checked"`

      default: not_checked

- `size_bytes: number or null`

  Size in bytes of the file's preferred downloadable variant, if known

#### Example

```bash
curl https://api.anthropic.com/v1/compliance/apps/chats/files/$CLAUDE_FILE_ID \
    -H 'anthropic-version: 2026-10-21' \
    -H "Authorization: Bearer $ANTHROPIC_COMPLIANCE_API_KEY"
```

##### Response (200)

```json
{
  "id": "claude_file_xyz789",
  "filename": "quarterly_report.pdf",
  "mime_type": "application/pdf",
  "size_bytes": 1048576,
  "md5": "5d41402abc4b2a76b9719d911017c592",
  "created_at": "2024-01-15T10:30:00Z",
  "message_ids": [
    "claude_chat_msg_abc123"
  ],
  "claude_chat_ids": [
    "claude_chat_def456"
  ]
}
```

### Delete file

**DELETE** `/v1/compliance/apps/chats/files/{claude_file_id}`

Permanently deletes a specific file. This is a destructive
operation that cannot be undone.

#### Path parameters

- `claude_file_id: string`

  The file ID (tagged ID, e.g., claude_file_abc123)

#### Headers

- `"anthropic-version": string`

  The version of the Claude API to use. Send an available version on every request. A request that sends any other value, including an empty one, returns a 400 error. This endpoint treats a request that omits this header as version `2023-06-01`; some other Compliance API endpoints return a 400 error instead.

  See [API versions](https://platform.claude.com/docs/en/api/versioning?sdk=http) for the available versions.

- `"x-api-key": optional string`

#### Returns

- `type: optional "claude_file_deleted"`

  Constant string confirming deletion

  default: claude_file_deleted

- `claude_file_id: string`

  The ID of the file that was deleted

- `id: string`

  **Deprecated**: Use `claude_file_id` instead; `id` always has the same value.

  Use `claude_file_id` instead; it has the same value.

#### Example

```bash
curl https://api.anthropic.com/v1/compliance/apps/chats/files/$CLAUDE_FILE_ID \
    -X DELETE \
    -H 'anthropic-version: 2026-10-21' \
    -H "Authorization: Bearer $ANTHROPIC_COMPLIANCE_API_KEY"
```

##### Response (200)

```json
{
  "claude_file_id": "claude_file_xyz789",
  "id": "claude_file_xyz789",
  "type": "claude_file_deleted"
}
```

### Download file content

**GET** `/v1/compliance/apps/chats/files/{claude_file_id}/content`

Downloads the binary content of a file referenced in chat messages.

An image file created on or after December 15, 2026 (UTC) downloads as the original
file, in its own format, with any embedded metadata such as location or Content
Credentials. An older image file, or one whose original is unavailable, usually
downloads as a JPEG copy, which may be resized and has no such metadata.

#### Path parameters

- `claude_file_id: string`

  The file ID (tagged ID, e.g., claude_file_abc123). Also use this endpoint for the id of any `project_file` that a project's attachments endpoint returns.

#### Headers

- `"anthropic-version": string`

  The version of the Claude API to use. Send an available version on every request. A request that sends any other value, including an empty one, returns a 400 error. This endpoint treats a request that omits this header as version `2023-06-01`; some other Compliance API endpoints return a 400 error instead.

  See [API versions](https://platform.claude.com/docs/en/api/versioning?sdk=http) for the available versions.

- `"x-api-key": optional string`

#### Example

```bash
curl https://api.anthropic.com/v1/compliance/apps/chats/files/$CLAUDE_FILE_ID/content \
    -H 'anthropic-version: 2026-10-21' \
    -H "Authorization: Bearer $ANTHROPIC_COMPLIANCE_API_KEY"
```

## Apps › Chats › Generated Files

### Get Claude-generated file metadata

**GET** `/v1/compliance/apps/chats/generated-files/{claude_gen_file_id}`

Returns metadata for a file the assistant created via tool use.

Use the sibling `/content` endpoint to download the bytes.

#### Path parameters

- `claude_gen_file_id: string`

  The generated-file id (e.g., 'claude_gen_file_abc123') as returned in `chat_messages[].generated_files[].id` from `GET /v1/compliance/apps/chats/{claude_chat_id}/messages`. Treat it as an opaque string; every id listed there is accepted.

#### Headers

- `"anthropic-version": string`

  The version of the Claude API to use. Send an available version on every request. A request that sends any other value, including an empty one, returns a 400 error. This endpoint treats a request that omits this header as version `2023-06-01`; some other Compliance API endpoints return a 400 error instead.

  See [API versions](https://platform.claude.com/docs/en/api/versioning?sdk=http) for the available versions.

- `"x-api-key": optional string`

#### Returns

- `id: string`

  Opaque generated-file id, e.g. 'claude_gen_file_abc123'.

- `claude_chat_id: string or null`

  The chat this generated file belongs to. When several chats use the file, one of them. Null when no chat is recorded for the file.

- `created_at: string or null`

  File creation timestamp, when available

  format: date-time

- `filename: string`

  Display name of the generated file

- `md5: string or null`

  Lowercase hex MD5 of the stored file. Null when no stored hash is available. The sibling `/content` endpoint also sets a `Content-MD5` header (base64 per RFC 1864) computed over the exact served bytes.

- `mime_type: string or null`

  MIME type of the stored file, when available

- `size_bytes: number or null`

  Size in bytes of the stored file, when available

#### Example

```bash
curl https://api.anthropic.com/v1/compliance/apps/chats/generated-files/$CLAUDE_GEN_FILE_ID \
    -H 'anthropic-version: 2026-10-21' \
    -H "Authorization: Bearer $ANTHROPIC_COMPLIANCE_API_KEY"
```

##### Response (200)

```json
{
  "id": "id",
  "claude_chat_id": "claude_chat_id",
  "created_at": "2019-12-27T18:11:19.117Z",
  "filename": "filename",
  "md5": "md5",
  "mime_type": "mime_type",
  "size_bytes": 0
}
```

### Download a Claude-generated file

**GET** `/v1/compliance/apps/chats/generated-files/{claude_gen_file_id}/content`

Downloads the binary content of a file the assistant created via tool use.

#### Path parameters

- `claude_gen_file_id: string`

  The generated-file id (e.g., 'claude_gen_file_abc123') as returned in `chat_messages[].generated_files[].id` from `GET /v1/compliance/apps/chats/{claude_chat_id}/messages`. Treat it as an opaque string; every id listed there is accepted.

#### Headers

- `"anthropic-version": string`

  The version of the Claude API to use. Send an available version on every request. A request that sends any other value, including an empty one, returns a 400 error. This endpoint treats a request that omits this header as version `2023-06-01`; some other Compliance API endpoints return a 400 error instead.

  See [API versions](https://platform.claude.com/docs/en/api/versioning?sdk=http) for the available versions.

- `"x-api-key": optional string`

#### Example

```bash
curl https://api.anthropic.com/v1/compliance/apps/chats/generated-files/$CLAUDE_GEN_FILE_ID/content \
    -H 'anthropic-version: 2026-10-21' \
    -H "Authorization: Bearer $ANTHROPIC_COMPLIANCE_API_KEY"
```

## Apps › Projects

### List projects

**GET** `/v1/compliance/apps/projects`

Lists project metadata with filtering capabilities. Results
are sorted chronologically (time ascending) by created_at.

#### Query parameters

- `created_at: optional object`

  - `gt: optional string`

    Filter projects created after this time (RFC 3339 format). See `created_at.gte` for polling advice.

    format: date-time

  - `gte: optional string`

    Filter projects created at or after this time (RFC 3339 format). A newly created project can appear behind projects already returned, so when polling, start each window well before the previous poll began and deduplicate by `id`. A project can also join the list with earlier timestamps; omit the time filters to list those too.

    format: date-time

  - `lt: optional string`

    Filter projects created before this time (RFC 3339 format)

    format: date-time

  - `lte: optional string`

    Filter projects created at or before this time (RFC 3339 format)

    format: date-time

- `limit: optional number`

  Maximum results (default: 20, max: 100)

  default: 20, minimum: 1, maximum: 100

- `"organization_ids[]": optional array of string`

  Filter by organization IDs (accepts `org_...` or organization UUID). Enumerate IDs via `GET /v1/compliance/organizations`.

- `page: optional string`

  Opaque pagination token from a previous response's `next_page` field. Pass this to retrieve the next page of results. Clients should treat this value as an opaque string and not attempt to parse or interpret its contents, as the format may change without notice.

- `updated_at: optional object`

  - `gt: optional string`

    Filter projects updated after this time (RFC 3339 format)

    format: date-time

  - `gte: optional string`

    Filter projects updated at or after this time (RFC 3339 format)

    format: date-time

  - `lt: optional string`

    Filter projects updated before this time (RFC 3339 format)

    format: date-time

  - `lte: optional string`

    Filter projects updated at or before this time (RFC 3339 format)

    format: date-time

- `"user_ids[]": optional array of string`

  Filter by user IDs. Enumerate IDs via `GET /v1/compliance/organizations/{org_uuid}/users`.

#### Headers

- `"anthropic-version": string`

  The version of the Claude API to use. Send an available version on every request. A request that sends any other value, including an empty one, returns a 400 error. This endpoint treats a request that omits this header as version `2023-06-01`; some other Compliance API endpoints return a 400 error instead.

  See [API versions](https://platform.claude.com/docs/en/api/versioning?sdk=http) for the available versions.

- `"x-api-key": optional string`

#### Returns

- `data: array of object`

  List of projects sorted by creation date ascending. A page can hold fewer than `limit` projects, even none, while `has_more` is true.

  - `id: string`

    Project identifier. Opaque: more than one prefix is in use (`claude_proj_`, `chan_`), so compare identifiers as whole strings and read a project's kind from `is_coordinated`.

  - `created_at: string`

    Project creation timestamp

    format: date-time

  - `deleted_at: string or null`

    Timestamp when the project was deleted by an end user, or null otherwise. Always null when `is_coordinated` is true.

    format: date-time

  - `href: string or null`

    URL to view this project in claude.ai

  - `is_coordinated: boolean`

    If true, the project's conversations are remote sessions; if false, they are chats

  - `is_private: boolean`

    If false, the project is visible to all organization members; if true the project is accessible only to the creator and specified collaborators. Always true when `is_coordinated` is true.

  - `name: string`

    Project name

  - `organization_uuid: string`

    Organization UUID this project belongs to

  - `updated_at: string`

    Project last update timestamp. When `is_coordinated` is true, it moves only when the project's own record changes: a message in one of its sessions does not move it.

    format: date-time

  - `user: object or null`

    Project creator information, or null if the creator's account has been deleted or the creator is no longer a member of an organization the key may read

    - `id: string`

      User identifier (tagged ID)

    - `email_address: string`

      User's email address

  - `organization_id: string`

    **Deprecated**

    Organization identifier (tagged ID)

- `has_more: boolean`

  Whether more records exist beyond the current result set

- `next_page: string or null`

  Token to retrieve the next page. Use this as the 'page' parameter in your next request

#### Example

```bash
curl https://api.anthropic.com/v1/compliance/apps/projects \
    -H 'anthropic-version: 2026-10-21' \
    -H "Authorization: Bearer $ANTHROPIC_COMPLIANCE_API_KEY"
```

##### Response (200)

```json
{
  "data": [
    {
      "id": "claude_proj_abc123",
      "name": "Q4 Product Planning",
      "created_at": "2025-06-01T10:00:00Z",
      "updated_at": "2025-06-15T14:30:00Z",
      "is_private": true,
      "organization_id": "org_abc123",
      "organization_uuid": "abc12345-6789-0abc-def0-123456789abc",
      "user": {
        "id": "user_xyz456",
        "email_address": "user@example.com"
      },
      "href": "https://claude.ai/project/abcdef01-2345-6789-abcd-ef0123456789"
    }
  ],
  "has_more": true,
  "next_page": "page_eyJjcmVhdGVkX2F0IjoiMjAyNS0wNi0wMVQxMDowMDowMFoiLCJ1dWlkIjoiYWJjMTIzIn0="
}
```

### Get project details

**GET** `/v1/compliance/apps/projects/{project_id}`

Get detailed information for a specific project.

#### Path parameters

- `project_id: string`

  The project ID, as the list endpoint returns it (e.g., claude_proj_abc123)

#### Headers

- `"anthropic-version": string`

  The version of the Claude API to use. Send an available version on every request. A request that sends any other value, including an empty one, returns a 400 error. This endpoint treats a request that omits this header as version `2023-06-01`; some other Compliance API endpoints return a 400 error instead.

  See [API versions](https://platform.claude.com/docs/en/api/versioning?sdk=http) for the available versions.

- `"x-api-key": optional string`

#### Returns

- `id: string`

  Project identifier. Opaque: more than one prefix is in use (`claude_proj_`, `chan_`), so compare identifiers as whole strings and read a project's kind from `is_coordinated`.

- `attachments_count: number`

  Number of attachments contained within this project

- `chats_count: number`

  Number of conversations contained within this project: its chats or, when `is_coordinated` is true, its remote sessions, counted up to 5,000

- `created_at: string`

  Project creation timestamp

  format: date-time

- `deleted_at: string or null`

  Timestamp when the project was deleted by an end user, or null otherwise. Always null when `is_coordinated` is true.

  format: date-time

- `description: string`

  Project description

- `href: string or null`

  URL to view this project in claude.ai

- `instructions: string`

  Project's custom instructions / prompt

- `is_coordinated: boolean`

  If true, the project's conversations are remote sessions; if false, they are chats

- `is_private: boolean`

  If false, the project is visible to all organization members; if true the project is accessible only to the creator and specified collaborators. Always true when `is_coordinated` is true.

- `name: string`

  Project name

- `organization_uuid: string`

  Organization UUID this project belongs to

- `tags: map[string]`

  The project's tags, as each tag key's text mapped to its value's text. Empty when tags aren't served for the project, so empty doesn't always mean that it has none.

- `updated_at: string`

  Project last update timestamp. When `is_coordinated` is true, it moves only when the project's own record changes: a message in one of its sessions does not move it.

  format: date-time

- `user: object or null`

  Project creator information, or null if the creator's account has been deleted or the creator is no longer a member of an organization the key may read

  - `id: string`

    User identifier (tagged ID)

  - `email_address: string`

    User's email address

- `organization_id: string`

  **Deprecated**

  Organization identifier (tagged ID)

#### Example

```bash
curl https://api.anthropic.com/v1/compliance/apps/projects/$PROJECT_ID \
    -H 'anthropic-version: 2026-10-21' \
    -H "Authorization: Bearer $ANTHROPIC_COMPLIANCE_API_KEY"
```

##### Response (200)

```json
{
  "id": "claude_proj_01Nm7PqRsTuVwXyZaBcDeFgH",
  "attachments_count": 3,
  "chats_count": 14,
  "created_at": "2025-03-12T18:22:41.123456Z",
  "deleted_at": "2019-12-27T18:11:19.117Z",
  "description": "Planning and research for the Q3 launch",
  "href": "https://claude.ai/project/3c9d2e1f-7a6b-4c58-9d3e-2f1a7b6c5d48",
  "instructions": "Focus on concise, actionable answers.",
  "is_coordinated": true,
  "is_private": true,
  "name": "Q3 Product Launch",
  "organization_id": "org_015eofRkKpogX7uDKUyvBTph",
  "organization_uuid": "a1b2c3d4-e5f6-4789-a012-3456789abcde",
  "tags": {
    "cost_code": "CC-100"
  },
  "updated_at": "2025-03-14T09:05:17.456789Z",
  "user": {
    "id": "user_01WxYzAbCdEfGhJkMnPqRsTu",
    "email_address": "jane.doe@example.com"
  }
}
```

### Delete project

**DELETE** `/v1/compliance/apps/projects/{project_id}`

Delete a project for compliance purposes.

Hard-deletes the project and all its associated data including:

- All project documents and files
- All role assignments
- Knowledge base (if RAG is enabled)
- Sync sources

Project must have no attached chats - returns 409 if chats exist.

#### Path parameters

- `project_id: string`

  The project ID, as the list endpoint returns it (e.g., claude_proj_abc123)

#### Headers

- `"anthropic-version": string`

  The version of the Claude API to use. Send an available version on every request. A request that sends any other value, including an empty one, returns a 400 error. This endpoint treats a request that omits this header as version `2023-06-01`; some other Compliance API endpoints return a 400 error instead.

  See [API versions](https://platform.claude.com/docs/en/api/versioning?sdk=http) for the available versions.

- `"x-api-key": optional string`

#### Returns

- `type: optional "claude_project_deleted"`

  Constant string confirming deletion.

  default: claude_project_deleted

- `claude_project_id: string`

  The ID of the Claude project that was deleted

- `id: string`

  **Deprecated**: Use `claude_project_id` instead; `id` always has the same value.

  Use `claude_project_id` instead; it has the same value.

#### Example

```bash
curl https://api.anthropic.com/v1/compliance/apps/projects/$PROJECT_ID \
    -X DELETE \
    -H 'anthropic-version: 2026-10-21' \
    -H "Authorization: Bearer $ANTHROPIC_COMPLIANCE_API_KEY"
```

##### Response (200)

```json
{
  "id": "id",
  "claude_project_id": "claude_project_id",
  "type": "claude_project_deleted"
}
```

## Apps › Projects › Attachments

### List project attachments

**GET** `/v1/compliance/apps/projects/{project_id}/attachments`

List files and documents attached to a project.

List files and project documents attached to the project referenced by project_id.
This includes the IDs of attached files, and attached project documents.

The raw binary content of attached files can be downloaded using the
GET /v1/compliance/apps/chats/files/{claude_file_id}/content endpoint.

The text content of attached project documents can be fetched using the
GET /v1/compliance/apps/projects/documents/{claude_proj_doc_id} endpoint.

#### Path parameters

- `project_id: string`

  The project ID, as the list endpoint returns it (e.g., claude_proj_abc123)

#### Query parameters

- `limit: optional number`

  Maximum results (default: 20, max: 100)

  default: 20, minimum: 1, maximum: 100

- `page: optional string`

  Opaque pagination token from a previous response's `next_page` field. Pass this to retrieve the next page of results. Clients should treat this value as an opaque string and not attempt to parse or interpret its contents, as the format may change without notice.

#### Headers

- `"anthropic-version": string`

  The version of the Claude API to use. Send an available version on every request. A request that sends any other value, including an empty one, returns a 400 error. This endpoint treats a request that omits this header as version `2023-06-01`; some other Compliance API endpoints return a 400 error instead.

  See [API versions](https://platform.claude.com/docs/en/api/versioning?sdk=http) for the available versions.

- `"x-api-key": optional string`

#### Returns

- `data: array of ProjectFile or ProjectDoc`

  List of attachments sorted chronologically by created_at, tie break by id

  - `ProjectFile object`

    File attachment reference for compliance responses.

    - `type: "project_file"`

      Discriminator marking this as a binary file

      default: project_file

    - `id: string`

      File identifier (e.g., 'claude_file_abcd'). Opaque: in a project whose `is_coordinated` is true it starts with `claude_proj_file_`, and each save of the file gives it a new `id` and `created_at`, after which the old `id` is not found.

    - `created_at: string`

      Creation timestamp (RFC 3339 format)

      format: date-time

    - `filename: string`

      Display name of the file (e.g., 'document.pdf'). In a project whose `is_coordinated` is true, its path from the project's root.

    - `md5: string or null`

      Lowercase hex MD5 of the file's preferred downloadable variant, when recorded. Null otherwise. Use the per-file `/metadata` endpoint for the authoritative value.

    - `mime_type: string`

      MIME type of the file's preferred downloadable variant when one is recorded, else 'application/octet-stream'. Use the per-file `/metadata` endpoint for the authoritative value.

    - `size_bytes: number or null`

      Size in bytes of the file's preferred downloadable variant, when recorded. Null otherwise. Use the per-file `/metadata` endpoint for the authoritative value.

  - `ProjectDoc object`

    Project document attachment reference for compliance responses.

    - `type: "project_doc"`

      Discriminator marking this as a plain text document

      default: project_doc

    - `id: string`

      Project document identifier (e.g., 'claude_proj_doc_abcd')

    - `created_at: string`

      Creation timestamp (RFC 3339 format)

      format: date-time

    - `filename: string`

      Display name of the document (e.g., 'document.txt')

    - `mime_type: "text/plain"`

      MIME type of the project document, always set to plain text

      default: text/plain

    - `updated_at: string or null`

      Last-modified timestamp of the document. Reserved for future use — currently always null.

      format: date-time

- `has_more: boolean`

  Whether more records exist beyond the current result set

- `next_page: string or null`

  To get the next page, use the 'next_page' from the current response as the 'page' in your next request

#### Example

```bash
curl https://api.anthropic.com/v1/compliance/apps/projects/$PROJECT_ID/attachments \
    -H 'anthropic-version: 2026-10-21' \
    -H "Authorization: Bearer $ANTHROPIC_COMPLIANCE_API_KEY"
```

##### Response (200)

```json
{
  "data": [
    {
      "id": "id",
      "created_at": "2019-12-27T18:11:19.117Z",
      "filename": "filename",
      "md5": "md5",
      "mime_type": "mime_type",
      "size_bytes": 0,
      "type": "project_file"
    }
  ],
  "has_more": true,
  "next_page": "next_page"
}
```

## Apps › Projects › Collaborators

### List project collaborators

**GET** `/v1/compliance/apps/projects/{project_id}/collaborators`

List the users, groups, and organization-wide grants on a project.

Each entry represents one active role assignment on the project. Principals
are returned as a discriminated union on `type` — an individual user, an
RBAC group, the whole organization, or all holders of an organization-level
role.

#### Path parameters

- `project_id: string`

  The project ID, as the list endpoint returns it (e.g., claude_proj_abc123)

#### Query parameters

- `limit: optional number`

  Maximum results (default: 20, max: 100)

  default: 20, minimum: 1, maximum: 100

- `page: optional string`

  Opaque pagination token from a previous response's `next_page` field. Pass this to retrieve the next page of results. Clients should treat this value as an opaque string and not attempt to parse or interpret its contents, as the format may change without notice.

#### Headers

- `"anthropic-version": string`

  The version of the Claude API to use. Send an available version on every request. A request that sends any other value, including an empty one, returns a 400 error. This endpoint treats a request that omits this header as version `2023-06-01`; some other Compliance API endpoints return a 400 error instead.

  See [API versions](https://platform.claude.com/docs/en/api/versioning?sdk=http) for the available versions.

- `"x-api-key": optional string`

#### Returns

- `data: array of User or Group or Organization or OrganizationRole`

  List of collaborators sorted chronologically by granted_at, tie break by the underlying role-assignment UUID

  - `User object`

    An individual user granted a role on a project.

    - `type: "user"`

      Discriminator marking this as an individual user collaborator

      default: user

    - `granted_at: string`

      When this collaborator was granted access (RFC 3339 format)

      format: date-time

    - `role: "admin" or "editor" or "owner" or "viewer"`

      Role granted on the project

      - `"admin"`

      - `"editor"`

      - `"owner"`

      - `"viewer"`

    - `user_id: string or null`

      Identifier of the user granted access (tagged ID), or null if their account has since been deleted

  - `Group object`

    An RBAC group granted a role on a project.

    - `type: "group"`

      Discriminator marking this as a group collaborator

      default: group

    - `granted_at: string`

      When this collaborator was granted access (RFC 3339 format)

      format: date-time

    - `group_id: string`

      Identifier of the group granted access (tagged ID)

    - `role: "admin" or "editor" or "owner" or "viewer"`

      Role granted on the project

      - `"admin"`

      - `"editor"`

      - `"owner"`

      - `"viewer"`

  - `Organization object`

    An entire organization granted a role on a project.

    - `type: "organization"`

      Discriminator marking this as an organization-wide grant

      default: organization

    - `granted_at: string`

      When this collaborator was granted access (RFC 3339 format)

      format: date-time

    - `organization_uuid: string`

      UUID of the organization granted access

    - `role: "admin" or "editor" or "owner" or "viewer"`

      Role granted on the project

      - `"admin"`

      - `"editor"`

      - `"owner"`

      - `"viewer"`

  - `OrganizationRole object`

    All holders of an organization-level role granted a role on a project.

    - `type: "organization_role"`

      Discriminator marking this as a grant to all organization members holding a specific org-level role

      default: organization_role

    - `granted_at: string`

      When this collaborator was granted access (RFC 3339 format)

      format: date-time

    - `organization_role: string`

      The organization-level role whose holders are granted access

    - `role: "admin" or "editor" or "owner" or "viewer"`

      Role granted on the project

      - `"admin"`

      - `"editor"`

      - `"owner"`

      - `"viewer"`

- `has_more: boolean`

  Whether more records exist beyond the current result set

- `next_page: string or null`

  To get the next page, use the 'next_page' from the current response as the 'page' in your next request

#### Example

```bash
curl https://api.anthropic.com/v1/compliance/apps/projects/$PROJECT_ID/collaborators \
    -H 'anthropic-version: 2026-10-21' \
    -H "Authorization: Bearer $ANTHROPIC_COMPLIANCE_API_KEY"
```

##### Response (200)

```json
{
  "data": [
    {
      "granted_at": "2019-12-27T18:11:19.117Z",
      "role": "admin",
      "type": "user",
      "user_id": "user_id"
    }
  ],
  "has_more": true,
  "next_page": "next_page"
}
```

## Apps › Projects › Documents

### Get project document content

**GET** `/v1/compliance/apps/projects/documents/{document_id}`

Get detailed information for a specific project document.

#### Path parameters

- `document_id: string`

  The document ID (tagged ID, e.g., claude_proj_doc_abc123)

#### Headers

- `"anthropic-version": string`

  The version of the Claude API to use. Send an available version on every request. A request that sends any other value, including an empty one, returns a 400 error. This endpoint treats a request that omits this header as version `2023-06-01`; some other Compliance API endpoints return a 400 error instead.

  See [API versions](https://platform.claude.com/docs/en/api/versioning?sdk=http) for the available versions.

- `"x-api-key": optional string`

#### Returns

- `id: string`

  Project document identifier (tagged ID)

- `content: string`

  Document text content

- `created_at: string`

  Document creation timestamp

  format: date-time

- `filename: string`

  Document filename

- `user: object or null`

  Document creator information, or null if the creator's account has been deleted or the creator is no longer a member of an organization the key may read

  - `id: string`

    User identifier (tagged ID)

  - `email_address: string`

    User's email address

#### Example

```bash
curl https://api.anthropic.com/v1/compliance/apps/projects/documents/$DOCUMENT_ID \
    -H 'anthropic-version: 2026-10-21' \
    -H "Authorization: Bearer $ANTHROPIC_COMPLIANCE_API_KEY"
```

##### Response (200)

```json
{
  "id": "claude_proj_doc_01Qr8StUvWxYzAbCdEfGhJjK",
  "content": "# Design notes\n\n- Item one\n- Item two\n",
  "created_at": "2025-03-12T18:22:41.123456Z",
  "filename": "design-notes.txt",
  "user": {
    "id": "user_01WxYzAbCdEfGhJkMnPqRsTu",
    "email_address": "jane.doe@example.com"
  }
}
```

### Get project document metadata

**GET** `/v1/compliance/apps/projects/documents/{document_id}/metadata`

Returns metadata for a project document, without the content body.

Use the sibling `GET /v1/compliance/apps/projects/documents/{document_id}`
endpoint to fetch the document text. The `md5` and `size_bytes`
fields here are computed over the UTF-8 encoding of that text, so a DLP
consumer can dedupe or match hashes without downloading every document.

#### Path parameters

- `document_id: string`

  The document ID (tagged ID, e.g., claude_proj_doc_abc123)

#### Headers

- `"anthropic-version": string`

  The version of the Claude API to use. Send an available version on every request. A request that sends any other value, including an empty one, returns a 400 error. This endpoint treats a request that omits this header as version `2023-06-01`; some other Compliance API endpoints return a 400 error instead.

  See [API versions](https://platform.claude.com/docs/en/api/versioning?sdk=http) for the available versions.

- `"x-api-key": optional string`

#### Returns

- `id: string`

  Project document identifier (tagged ID)

- `claude_project_id: string`

  The project this document belongs to

- `created_at: string`

  Document creation timestamp

  format: date-time

- `filename: string`

  Document filename

- `md5: string`

  Lowercase hex MD5 of the document content (UTF-8 encoded). Matches the `content` field returned by the sibling content endpoint.

- `mime_type: "text/plain"`

  MIME type of the document content, always plain text

  default: text/plain

- `size_bytes: number`

  Size in bytes of the document content (UTF-8 encoded)

- `user: object or null`

  Document creator information, or null if the creator's account has been deleted or the creator is no longer a member of an organization the key may read

  - `id: string`

    User identifier (tagged ID)

  - `email_address: string`

    User's email address

#### Example

```bash
curl https://api.anthropic.com/v1/compliance/apps/projects/documents/$DOCUMENT_ID/metadata \
    -H 'anthropic-version: 2026-10-21' \
    -H "Authorization: Bearer $ANTHROPIC_COMPLIANCE_API_KEY"
```

##### Response (200)

```json
{
  "id": "id",
  "claude_project_id": "claude_project_id",
  "created_at": "2019-12-27T18:11:19.117Z",
  "filename": "filename",
  "md5": "md5",
  "mime_type": "text/plain",
  "size_bytes": 0,
  "user": {
    "id": "user_01WxYzAbCdEfGhJkMnPqRsTu",
    "email_address": "jane.doe@example.com"
  }
}
```

### Delete project document

**DELETE** `/v1/compliance/apps/projects/documents/{document_id}`

Delete a project document for compliance purposes.

Hard-deletes the project document permanently.

#### Path parameters

- `document_id: string`

  The document ID (tagged ID, e.g., claude_proj_doc_abc123)

#### Headers

- `"anthropic-version": string`

  The version of the Claude API to use. Send an available version on every request. A request that sends any other value, including an empty one, returns a 400 error. This endpoint treats a request that omits this header as version `2023-06-01`; some other Compliance API endpoints return a 400 error instead.

  See [API versions](https://platform.claude.com/docs/en/api/versioning?sdk=http) for the available versions.

- `"x-api-key": optional string`

#### Returns

- `type: "claude_project_document_deleted"`

  Constant string confirming deletion.

  default: claude_project_document_deleted

- `claude_project_document_id: string`

  The ID of the project document that was deleted

- `id: string`

  **Deprecated**: Use `claude_project_document_id` instead; `id` always has the same value.

  Use `claude_project_document_id` instead; it has the same value.

#### Example

```bash
curl https://api.anthropic.com/v1/compliance/apps/projects/documents/$DOCUMENT_ID \
    -X DELETE \
    -H 'anthropic-version: 2026-10-21' \
    -H "Authorization: Bearer $ANTHROPIC_COMPLIANCE_API_KEY"
```

##### Response (200)

```json
{
  "id": "id",
  "claude_project_document_id": "claude_project_document_id",
  "type": "claude_project_document_deleted"
}
```

## Apps › Artifacts

### Get artifact metadata

**GET** `/v1/compliance/apps/artifacts/{artifact_version_id}`

Returns metadata for an artifact version, without the content body.

Use the sibling `/content` endpoint to fetch the artifact text. The
`md5` and `size_bytes` fields here are computed over the UTF-8
encoding of that text, so a DLP consumer can dedupe or match hashes
without downloading every artifact.

#### Path parameters

- `artifact_version_id: string`

  The artifact version ID (tagged ID, e.g., claude_artifact_version_abc123)

#### Headers

- `"anthropic-version": string`

  The version of the Claude API to use. Send an available version on every request. A request that sends any other value, including an empty one, returns a 400 error. This endpoint treats a request that omits this header as version `2023-06-01`; some other Compliance API endpoints return a 400 error instead.

  See [API versions](https://platform.claude.com/docs/en/api/versioning?sdk=http) for the available versions.

- `"x-api-key": optional string`

#### Returns

- `id: string`

  Artifact ID e.g. 'claude_artifact_abc123'

- `artifact_type: string or null`

  MIME-like artifact type e.g. 'application/vnd.ant.code'

- `claude_chat_id: string`

  The chat this artifact belongs to

- `created_at: string`

  Artifact version creation timestamp

  format: date-time

- `md5: string`

  Lowercase hex MD5 of the artifact content (UTF-8 encoded). Matches the `content` field returned by the sibling `/content` endpoint.

- `size_bytes: number`

  Size in bytes of the artifact content (UTF-8 encoded)

- `title: string or null`

  Artifact title

- `version_id: string`

  Artifact version ID e.g. 'claude_artifact_version_abc123'

#### Example

```bash
curl https://api.anthropic.com/v1/compliance/apps/artifacts/$ARTIFACT_VERSION_ID \
    -H 'anthropic-version: 2026-10-21' \
    -H "Authorization: Bearer $ANTHROPIC_COMPLIANCE_API_KEY"
```

##### Response (200)

```json
{
  "id": "id",
  "artifact_type": "artifact_type",
  "claude_chat_id": "claude_chat_id",
  "created_at": "2019-12-27T18:11:19.117Z",
  "md5": "md5",
  "size_bytes": 0,
  "title": "title",
  "version_id": "version_id"
}
```

### Download artifact content

**GET** `/v1/compliance/apps/artifacts/{artifact_version_id}/content`

Download the content of an artifact version for compliance purposes.

Returns the full text content of the artifact version.

#### Path parameters

- `artifact_version_id: string`

  The artifact version ID (tagged ID, e.g., claude_artifact_version_abc123)

#### Headers

- `"anthropic-version": string`

  The version of the Claude API to use. Send an available version on every request. A request that sends any other value, including an empty one, returns a 400 error. This endpoint treats a request that omits this header as version `2023-06-01`; some other Compliance API endpoints return a 400 error instead.

  See [API versions](https://platform.claude.com/docs/en/api/versioning?sdk=http) for the available versions.

- `"x-api-key": optional string`

#### Example

```bash
curl https://api.anthropic.com/v1/compliance/apps/artifacts/$ARTIFACT_VERSION_ID/content \
    -H 'anthropic-version: 2026-10-21' \
    -H "Authorization: Bearer $ANTHROPIC_COMPLIANCE_API_KEY"
```

## Apps › Sessions › Local

### List local sessions

**GET** `/v1/compliance/apps/sessions/local`

List local sessions across the organizations the key may read.

Results are ordered by `created_at` descending. Pagination is
forward-only via `next_page`; there is no reverse cursor.

#### Query parameters

- `created_at: optional object`

  - `gt: optional string`

    Only return sessions whose first inference call is strictly after this time (RFC 3339; a UTC offset is required).

    format: date-time

  - `gte: optional string`

    Only return sessions whose first inference call is at or after this time (RFC 3339; a UTC offset is required).

    format: date-time

  - `lt: optional string`

    Only return sessions whose first inference call is strictly before this time (RFC 3339; a UTC offset is required).

    format: date-time

  - `lte: optional string`

    Only return sessions whose first inference call is at or before this time (RFC 3339; a UTC offset is required).

    format: date-time

- `limit: optional number`

  Maximum results (default: 100, max: 500)

  default: 100, minimum: 1, maximum: 500

- `page: optional string`

  Opaque pagination token from a previous response's `next_page` field. Pass this to retrieve the next page of results. Clients should treat this value as an opaque string and not attempt to parse or interpret its contents, as the format may change without notice.

- `updated_at: optional object`

  - `gte: optional string`

    Only return sessions whose last inference call is at or after this time (RFC 3339; a UTC offset is required). Combines with the `created_at` filters and does not change the ordering or pagination. Use it to poll for sessions that have been active since a previous pass — a session that becomes active later can only enter the result, never leave it.

    format: date-time

#### Headers

- `"anthropic-version": string`

  The version of the Claude API to use. Send an available version on every request. A request that sends any other value, including an empty one, returns a 400 error. This endpoint treats a request that omits this header as version `2023-06-01`; some other Compliance API endpoints return a 400 error instead.

  See [API versions](https://platform.claude.com/docs/en/api/versioning?sdk=http) for the available versions.

- `"x-api-key": optional string`

#### Returns

- `data: array of object`

  Page of local sessions, ordered by `created_at` descending; ties are broken by a fixed server-side order. `updated_at` never participates in the ordering; the `updated_at.gte` query parameter filters on it without changing the order or the pagination cursor.

  - `type: "compliance_local_session"`

    default: compliance_local_session

  - `id: string`

    Local session identifier, prefixed `clls_`. Unique within the parent organization. Treat as an opaque string; the format may change without notice.

  - `created_at: string`

    Timestamp of the session's first retained inference call (RFC 3339, UTC). When a session's activity spans the child organization's retention boundary, calls older than the boundary are no longer reflected, so this value is the timestamp of the earliest retained call: always strictly after the boundary, never the boundary itself.

    format: date-time

  - `organization_uuid: string`

    UUID of the child organization the session belongs to

  - `product_surface: string or null`

    The product the session ran in: `cowork` (Cowork in Claude Desktop on the user's machine); `claude_code` (Claude Code); `claude_science` (Claude Science); `claude_in_chrome` (the Claude in Chrome browser extension's built-in chat); `office_agents/excel`, `office_agents/powerpoint`, `office_agents/word` or `office_agents/outlook` (Claude for Microsoft 365, by app); `office_agents/google_docs`, `office_agents/google_sheets` or `office_agents/google_slides` (the Claude add-ins for Google Docs, Google Sheets, and Google Slides, by app); or `office_agents` alone (Claude for Microsoft 365 or one of the Google add-ins, app not identified). New values appear as coverage expands; treat unrecognized values as opaque. `null` when the surface was not recorded.

  - `tags: map[string]`

    The tags that the session's latest retained inference call was sent with, as each tag key's text mapped to its value's text. A tag change shows after the session's next call. Empty when that call had no tags, such as one made in a project, or when the organization's tags aren't served.

  - `truncated: boolean`

    True when the session has more inference calls than the service can return for one session (100,000). The messages endpoint then returns only the session's earliest calls, up to that many, and ends before the session does; `updated_at` is a lower bound on the latest call and can differ between the list and retrieve endpoints. False for every session within that bound.

    default: false

  - `updated_at: string`

    Timestamp of the session's last retained inference call (RFC 3339, UTC). Always at or after `created_at`. When a session's activity spans the child organization's retention boundary, calls older than the boundary are no longer reflected — but because retention removes only the oldest calls, this value (unlike `created_at`) is unaffected until the entire session has aged out. On the list endpoint this value is a lower bound: for a session still active at a page boundary or the upper end of a `created_at` window it can momentarily lag the session's true last activity. Retrieving the session, or its messages, always reflects the exact latest retained call.

    format: date-time

  - `user: object`

    The authenticated user at the time of the session. Always set; `user.id` is always populated. `user.email_address` is null when the user's account has been deleted or the user is no longer a member of an organization the key may read.

    - `id: string`

      User identifier (tagged ID, prefixed `user_`). Always set, so attribution survives after the user's account is deleted or the user leaves the organizations the key may read.

    - `email_address: string or null`

      User's email address. Null when the user's account has been deleted or the user is no longer a member of an organization the key may read. The messages endpoint does not resolve email addresses; this field is always null there.

  - `workspace_id: string or null`

    Workspace identifier (tagged ID, prefixed `wrkspc_`). Null for sessions not attributed to a workspace.

- `next_page: string or null`

  Opaque pagination cursor (prefixed `page_`) for the next page. Null when there is no further page. Treat as an opaque string; the format may change without notice.

#### Example

```bash
curl https://api.anthropic.com/v1/compliance/apps/sessions/local \
    -H 'anthropic-version: 2026-10-21' \
    -H "Authorization: Bearer $ANTHROPIC_COMPLIANCE_API_KEY"
```

##### Response (200)

```json
{
  "data": [
    {
      "type": "compliance_local_session",
      "id": "clls_eyJ2IjoxLCJvIjoiOWEx…",
      "organization_uuid": "9a1e0000-0000-0000-0000-000000000000",
      "workspace_id": "wrkspc_01SvYKoWVRVHoEbwESNvzYdR",
      "user": {
        "id": "user_01GpKpLmNoPqRsTuVwXyZaBc",
        "email_address": "engineer@example.com"
      },
      "product_surface": "cowork",
      "created_at": "2026-07-09T14:02:11Z",
      "updated_at": "2026-07-09T15:47:33Z"
    }
  ]
}
```

### Retrieve a local session

**GET** `/v1/compliance/apps/sessions/local/{local_session_id}`

Retrieve one local session.

The response is the same session object the list endpoint returns,
with `user.email_address` resolved the same way. Retention is
enforced when the response is served: a session whose every
inference call has aged out returns 404.

#### Path parameters

- `local_session_id: string`

#### Headers

- `"anthropic-version": string`

  The version of the Claude API to use. Send an available version on every request. A request that sends any other value, including an empty one, returns a 400 error. This endpoint treats a request that omits this header as version `2023-06-01`; some other Compliance API endpoints return a 400 error instead.

  See [API versions](https://platform.claude.com/docs/en/api/versioning?sdk=http) for the available versions.

- `"x-api-key": optional string`

#### Returns

- `type: "compliance_local_session"`

  default: compliance_local_session

- `id: string`

  Local session identifier, prefixed `clls_`. Unique within the parent organization. Treat as an opaque string; the format may change without notice.

- `created_at: string`

  Timestamp of the session's first retained inference call (RFC 3339, UTC). When a session's activity spans the child organization's retention boundary, calls older than the boundary are no longer reflected, so this value is the timestamp of the earliest retained call: always strictly after the boundary, never the boundary itself.

  format: date-time

- `organization_uuid: string`

  UUID of the child organization the session belongs to

- `product_surface: string or null`

  The product the session ran in: `cowork` (Cowork in Claude Desktop on the user's machine); `claude_code` (Claude Code); `claude_science` (Claude Science); `claude_in_chrome` (the Claude in Chrome browser extension's built-in chat); `office_agents/excel`, `office_agents/powerpoint`, `office_agents/word` or `office_agents/outlook` (Claude for Microsoft 365, by app); `office_agents/google_docs`, `office_agents/google_sheets` or `office_agents/google_slides` (the Claude add-ins for Google Docs, Google Sheets, and Google Slides, by app); or `office_agents` alone (Claude for Microsoft 365 or one of the Google add-ins, app not identified). New values appear as coverage expands; treat unrecognized values as opaque. `null` when the surface was not recorded.

- `tags: map[string]`

  The tags that the session's latest retained inference call was sent with, as each tag key's text mapped to its value's text. A tag change shows after the session's next call. Empty when that call had no tags, such as one made in a project, or when the organization's tags aren't served.

- `truncated: boolean`

  True when the session has more inference calls than the service can return for one session (100,000). The messages endpoint then returns only the session's earliest calls, up to that many, and ends before the session does; `updated_at` is a lower bound on the latest call and can differ between the list and retrieve endpoints. False for every session within that bound.

  default: false

- `updated_at: string`

  Timestamp of the session's last retained inference call (RFC 3339, UTC). Always at or after `created_at`. When a session's activity spans the child organization's retention boundary, calls older than the boundary are no longer reflected — but because retention removes only the oldest calls, this value (unlike `created_at`) is unaffected until the entire session has aged out. On the list endpoint this value is a lower bound: for a session still active at a page boundary or the upper end of a `created_at` window it can momentarily lag the session's true last activity. Retrieving the session, or its messages, always reflects the exact latest retained call.

  format: date-time

- `user: object`

  The authenticated user at the time of the session. Always set; `user.id` is always populated. `user.email_address` is null when the user's account has been deleted or the user is no longer a member of an organization the key may read.

  - `id: string`

    User identifier (tagged ID, prefixed `user_`). Always set, so attribution survives after the user's account is deleted or the user leaves the organizations the key may read.

  - `email_address: string or null`

    User's email address. Null when the user's account has been deleted or the user is no longer a member of an organization the key may read. The messages endpoint does not resolve email addresses; this field is always null there.

- `workspace_id: string or null`

  Workspace identifier (tagged ID, prefixed `wrkspc_`). Null for sessions not attributed to a workspace.

#### Example

```bash
curl https://api.anthropic.com/v1/compliance/apps/sessions/local/$LOCAL_SESSION_ID \
    -H 'anthropic-version: 2026-10-21' \
    -H "Authorization: Bearer $ANTHROPIC_COMPLIANCE_API_KEY"
```

##### Response (200)

```json
{
  "type": "compliance_local_session",
  "id": "clls_eyJ2IjoxLCJvIjoiOWEx…",
  "organization_uuid": "9a1e0000-0000-0000-0000-000000000000",
  "workspace_id": "wrkspc_01SvYKoWVRVHoEbwESNvzYdR",
  "user": {
    "id": "user_01GpKpLmNoPqRsTuVwXyZaBc",
    "email_address": "engineer@example.com"
  },
  "product_surface": "cowork",
  "created_at": "2026-07-09T14:02:11Z",
  "updated_at": "2026-07-09T15:47:33Z"
}
```

## Apps › Sessions › Local › Messages

### Retrieve local session messages

**GET** `/v1/compliance/apps/sessions/local/{local_session_id}/messages`

Read one local session's transcript, oldest-first by default.

Retention is enforced read-side: turns at or before the child
organization's retention boundary are never returned; a session
that straddles the boundary carries one leading
`content_unavailable` placeholder (`reason: "retention_elapsed"`)
in their place. The boundary is pinned on the walk's first page and
honored for 24 hours: a cursor older than that is rejected with an
explicit 400; restart the walk to read under the current boundary.

On a very large session, some pages are too large to read and return a
400; retrying does not help. If the request used `order=desc`, read the
session oldest first from its first page instead (omit `order` and
`page`, then follow `next_page`). Rarely, an oldest-first page returns
this 400 too; contact Anthropic support and quote the `request-id`
response header.

#### Path parameters

- `local_session_id: string`

#### Query parameters

- `limit: optional number`

  Maximum results (default: 100, max: 1000)

  default: 100, minimum: 1, maximum: 1000

- `order: optional "asc" or "desc"`

  Sort direction. `asc` (oldest-first, default) or `desc`. On very large sessions some pages are too large to read and return a 400, far more often with `desc`; read those sessions with `asc`, starting again from the first page.

  default: asc

  - `"asc"`

  - `"desc"`

- `page: optional string`

  Opaque pagination token from a previous response's `next_page` field. Pass this to retrieve the next page of results. Clients should treat this value as an opaque string and not attempt to parse or interpret its contents, as the format may change without notice.

- `tool_result_max_bytes: optional number`

  Truncate each text item inside a tool result to at most this many bytes (cut on a code-point boundary). Pass `-1` to request the server maximum (approximately 1 MiB); larger values are clamped to it. `0` is not a valid value.

  default: 10000, minimum: -1, maximum: 2147483647

- `tool_use_input_max_bytes: optional number`

  Truncate each tool-use input to at most this many bytes (cut on a code-point boundary so the result is valid UTF-8). Pass `-1` to request the server maximum (approximately 1 MiB); larger values are clamped to it. `0` is not a valid value.

  default: 10000, minimum: -1, maximum: 2147483647

#### Headers

- `"anthropic-version": string`

  The version of the Claude API to use. Send an available version on every request. A request that sends any other value, including an empty one, returns a 400 error. This endpoint treats a request that omits this header as version `2023-06-01`; some other Compliance API endpoints return a 400 error instead.

  See [API versions](https://platform.claude.com/docs/en/api/versioning?sdk=http) for the available versions.

- `"x-api-key": optional string`

#### Returns

- `data: array of object`

  Transcript turns for this page, in call order: oldest call first by default, newest call first with `order=desc`. The messages of one call carry the call's timestamp and follow each other in transcript order; a page boundary can fall between them.

  - `type: "compliance_local_session_message"`

    default: compliance_local_session_message

  - `id: string`

    Message identifier, prefixed `clsm_`. Stable for as long as the message's turn is retained: identifiers of retained turns do not change as older turns age out of the organization's retention period. The `retention_elapsed` placeholder's identifier is distinct from every retained turn's and changes only when further turns age out.

  - `content: array of Text or ToolUse or ToolResult`

    Content blocks within the message, discriminated on `type` (`text` / `tool_use` / `tool_result`: the same discriminator values as the claude.ai chat-messages endpoint; the tool variants omit `integration_name` and `mcp_server_url`, and `text` carries `truncated`). Extended-thinking content is never included. The request's `system` field is never included; a presence-only marker message is emitted when it was set. The request's `tools[]` definitions are never included as transcript messages. Project-level instructions (such as CLAUDE.md files) appear in the message stream as a user-role context block and are included. Empty when `provenance.type` is `content_unavailable`.

    - `Text object`

      Text content block.

      - `type: "text"`

        default: text

      - `text: string`

        Text content from the user or the assistant

      - `truncated: boolean`

        True when `text` was shortened by the server's fixed per-string bound (approximately 1 MiB), or when ancillary content the block carried (such as citations) was omitted, or when this block stands in for a non-text block whose content is not shown, or when it is an explanatory marker the server inserted (its text enclosed in square brackets, e.g. prefacing client-asserted history). There is no request parameter that raises the per-string bound.

        default: false

    - `ToolUse object`

      Tool invocation requested by the assistant.

      - `type: "tool_use"`

        default: tool_use

      - `id: string or null`

        Tool-use ID, e.g. 'toolu_01AbC...'

      - `input: string`

        Arguments passed to the tool, as a JSON-encoded string. May be shortened (see the `truncated` field); a truncated value is cut mid-document and is not valid JSON.

      - `name: string`

        Name of the tool invoked

      - `truncated: boolean`

        True when `input` was shortened. Pass `tool_use_input_max_bytes=-1` to request the server maximum.

        default: false

    - `ToolResult object`

      Result returned by a tool invocation.

      - `type: "tool_result"`

        default: tool_result

      - `content: array of object`

        Text content returned by the tool. Non-text item types are omitted and signalled via `truncated` with an in-band item-count marker.

        - `type: "text"`

          default: text

        - `text: string`

          Text returned by the tool

      - `is_error: boolean`

        True when the tool reported an error

      - `name: string`

        Name of the tool that produced this result

      - `tool_use_id: string or null`

        ID of the tool_use block this result responds to

      - `truncated: boolean`

        True when one or more text items in `content` were shortened or non-text items were omitted. Pass `tool_result_max_bytes=-1` to request the server maximum.

        default: false

  - `created_at: string`

    When the message was recorded (RFC 3339, UTC)

    format: date-time

  - `model: string or null`

    The model that served this assistant turn, as reported in the `model` field of the underlying Messages API response. Null on user messages and on any assistant message whose `provenance` is set: client-asserted history and synthetic markers were not produced by a model during this session, and for unavailable content the serving model is not known.

  - `provenance: ContentUnavailable or ClientAsserted or SyntheticMarker or null`

    Where this turn's content came from, discriminated on `type`. Null (the common case) means verified content: on an assistant message, content Claude produced during this session; on a user message, content the client sent in a user turn, not necessarily written by a person. `content_unavailable`: the turn's content cannot be returned and `content` is empty; `reason` says why. `client_asserted`: assistant content the client supplied as conversation history; `content` shows what the model received but its authorship is not verified; never on user-role messages. `synthetic_marker`: a transcript marker the endpoint generated rather than content either party sent during the session. Both `client_asserted` and `synthetic_marker` can result from normal request or client processing, not only client modification. Callers should tolerate unrecognized `type` values.

    - `ContentUnavailable object`

      The turn's content cannot be returned; `content` is empty.

      - `type: "content_unavailable"`

        default: content_unavailable

      - `reason: string`

        Why this turn's content cannot be returned, e.g. `not_captured` (the content was not captured for compliance retrieval), `client_aborted` (the client closed the connection or cancelled the request before the response completed, so the response was not captured for this turn; any partial output already streamed to the client is not included; assistant-role turns only), `cmek_key_revoked` (the content is encrypted under the organization's customer-managed key and that key is unavailable), `retention_elapsed` (the content lies past the organization's retention boundary; on the placeholder standing in for every pre-boundary turn), `oversize` (the message exceeds the server's per-message size bound even after per-block truncation), or `not_yet_available` (the turn was recorded less than about four hours ago and storage did not return its content, for example because it has not arrived yet). Callers should tolerate unrecognized values. The content of a `not_yet_available` turn is not guaranteed to arrive: a later read may return its content or a different reason, and a turn still missing after about four hours reads `not_captured`. To check again, read the session again from its first page; a page cursor you already hold may not return this turn again. When the content arrives, its messages can have different `id`s from this placeholder. `not_captured` is not proof that no record was stored: content that the storage layer's access policies withhold also reads `not_captured`, or `not_yet_available` while the turn is recent.

    - `ClientAsserted object`

      Assistant content the client supplied as conversation history
      rather than produced by Claude during this session. `content` shows
      what the model received but its authorship is not verified; this can
      result from normal request or client processing, not only client
      modification. Never on user-role messages.

      - `type: "client_asserted"`

        default: client_asserted

    - `SyntheticMarker object`

      A transcript marker generated by the endpoint rather than sent by
      either party during the session. Marker messages indicate that the
      prompt history diverged from what was captured, that the request's
      `system` field was present but is not shown, or that earlier turns
      that a request re-sent as history were withheld because they cannot
      be dated against the child organization's data-retention period
      (only for organizations with a finite retention period; the request's
      new user input after its last assistant turn is not affected). The
      marker's text names the cause. Markers that report a mismatch with
      captured history can result from normal request or client processing,
      not only client modification.

      - `type: "synthetic_marker"`

        default: synthetic_marker

  - `role: "assistant" or "user"`

    Message role (`user` or `assistant`)

    - `"assistant"`

    - `"user"`

- `next_page: string or null`

  Opaque pagination cursor (prefixed `page_`) for the next page. Null when there is no further page. Treat as an opaque string; the format may change without notice.

- `session: object`

  The local session the messages belong to. `user.email_address` is always null on this endpoint; the messages endpoint does not resolve email addresses.

  - `type: "compliance_local_session"`

    default: compliance_local_session

  - `id: string`

    Local session identifier, prefixed `clls_`. Unique within the parent organization. Treat as an opaque string; the format may change without notice.

  - `created_at: string`

    Timestamp of the session's first retained inference call (RFC 3339, UTC). When a session's activity spans the child organization's retention boundary, calls older than the boundary are no longer reflected, so this value is the timestamp of the earliest retained call: always strictly after the boundary, never the boundary itself.

    format: date-time

  - `organization_uuid: string`

    UUID of the child organization the session belongs to

  - `product_surface: string or null`

    The product the session ran in: `cowork` (Cowork in Claude Desktop on the user's machine); `claude_code` (Claude Code); `claude_science` (Claude Science); `claude_in_chrome` (the Claude in Chrome browser extension's built-in chat); `office_agents/excel`, `office_agents/powerpoint`, `office_agents/word` or `office_agents/outlook` (Claude for Microsoft 365, by app); `office_agents/google_docs`, `office_agents/google_sheets` or `office_agents/google_slides` (the Claude add-ins for Google Docs, Google Sheets, and Google Slides, by app); or `office_agents` alone (Claude for Microsoft 365 or one of the Google add-ins, app not identified). New values appear as coverage expands; treat unrecognized values as opaque. `null` when the surface was not recorded.

  - `tags: map[string]`

    The tags that the session's latest retained inference call was sent with, as each tag key's text mapped to its value's text. A tag change shows after the session's next call. Empty when that call had no tags, such as one made in a project, or when the organization's tags aren't served.

  - `truncated: boolean`

    True when the session has more inference calls than the service can return for one session (100,000). The messages endpoint then returns only the session's earliest calls, up to that many, and ends before the session does; `updated_at` is a lower bound on the latest call and can differ between the list and retrieve endpoints. False for every session within that bound.

    default: false

  - `updated_at: string`

    Timestamp of the session's last retained inference call (RFC 3339, UTC). Always at or after `created_at`. When a session's activity spans the child organization's retention boundary, calls older than the boundary are no longer reflected — but because retention removes only the oldest calls, this value (unlike `created_at`) is unaffected until the entire session has aged out. On the list endpoint this value is a lower bound: for a session still active at a page boundary or the upper end of a `created_at` window it can momentarily lag the session's true last activity. Retrieving the session, or its messages, always reflects the exact latest retained call.

    format: date-time

  - `user: object`

    The authenticated user at the time of the session. Always set; `user.id` is always populated. `user.email_address` is null when the user's account has been deleted or the user is no longer a member of an organization the key may read.

    - `id: string`

      User identifier (tagged ID, prefixed `user_`). Always set, so attribution survives after the user's account is deleted or the user leaves the organizations the key may read.

    - `email_address: string or null`

      User's email address. Null when the user's account has been deleted or the user is no longer a member of an organization the key may read. The messages endpoint does not resolve email addresses; this field is always null there.

  - `workspace_id: string or null`

    Workspace identifier (tagged ID, prefixed `wrkspc_`). Null for sessions not attributed to a workspace.

#### Example

```bash
curl https://api.anthropic.com/v1/compliance/apps/sessions/local/$LOCAL_SESSION_ID/messages \
    -H 'anthropic-version: 2026-10-21' \
    -H "Authorization: Bearer $ANTHROPIC_COMPLIANCE_API_KEY"
```

##### Response (200)

```json
{
  "data": [
    {
      "id": "clsm_eyJ2IjoxLCJsIjoi…",
      "content": [
        {
          "text": "text",
          "truncated": true,
          "type": "text"
        }
      ],
      "created_at": "2025-03-12T18:22:41.123456Z",
      "model": "claude-opus-5",
      "provenance": null,
      "role": "assistant",
      "type": "compliance_local_session_message"
    }
  ],
  "next_page": "page_eyJ2IjoxLCJmIjoibSIs…",
  "session": {
    "id": "clls_eyJ2IjoxLCJvIjoiOWEx…",
    "created_at": "2025-03-12T18:22:41.123456Z",
    "organization_uuid": "a1b2c3d4-e5f6-4789-a012-3456789abcde",
    "product_surface": "cowork",
    "tags": {
      "foo": "string"
    },
    "truncated": true,
    "type": "compliance_local_session",
    "updated_at": "2025-03-12T18:22:41.123456Z",
    "user": {
      "id": "user_01WxYzAbCdEfGhJkMnPqRsTu",
      "email_address": "jane.doe@example.com"
    },
    "workspace_id": "wrkspc_01SvYKoWVRVHoEbwESNvzYdR"
  }
}
```

## Apps › Sessions › Remote

### List remote sessions

**GET** `/v1/compliance/apps/sessions/remote`

List remote sessions (Cowork sessions that run in Anthropic-managed
cloud environments) across the organizations the key may read.

Each entry carries session metadata only; retrieve a session's
transcript from the messages endpoint. By default the list spans every
such organization; pass up to 500 `organization_ids[]` values to
narrow it. Pass 1 to 10 `user_ids[]` values to scope the
list to specific users: that filter matches the session's owning user,
so agent-owned sessions are excluded whenever it is set. Bound results
in time with the `created_at` range parameters (`created_at.gte`,
`created_at.gt`, `created_at.lt`, `created_at.lte`; RFC 3339). To list
the sessions with transcript activity since a time, use
`order_by=updated_at` with `updated_at.gte` or `updated_at.gt`.

Results are sorted newest first by `created_at`, or, with
`order_by=updated_at`, least recently active first, with at most `limit`
sessions per page (default 100, maximum 500). Pagination is
forward-only: pass the response's `next_page` value back as `page` to
retrieve the next page, and stop when `next_page` is null.

Returns 403 with the `error_code` `organization_compliance_restricted` in
`error.details` when an organization the request covers, or the key's own
organization, has compliance settings that do not allow its remote
sessions to be listed through the Compliance API. No sessions are
returned, and the error does not say which organization it is.

#### Query parameters

- `created_at: optional object`

  - `gt: optional string`

    Filter remote sessions created after this time (RFC 3339 format). See `created_at.gte` for polling advice.

    format: date-time

  - `gte: optional string`

    Filter remote sessions created at or after this time (RFC 3339 format). A session can join the list some time after its `created_at`, behind sessions already returned, so when polling, start each window well before the previous poll began and deduplicate by `id`. An overlap does not cover every such session; omit the time filters to list those too.

    format: date-time

  - `lt: optional string`

    Filter remote sessions created before this time (RFC 3339 format)

    format: date-time

  - `lte: optional string`

    Filter remote sessions created at or before this time (RFC 3339 format)

    format: date-time

- `limit: optional number`

  Maximum results (default: 100, max: 500)

  default: 100, minimum: 1, maximum: 500

- `order_by: optional "created_at" or "updated_at"`

  Sort key. `created_at` (default) lists the newest sessions first. `updated_at` lists the least recently active first. It requires `updated_at.gte` or `updated_at.gt` on every page, within the last 30 days on the first, and allows no other filter except `organization_ids[]`.

  default: created_at

  - `"created_at"`

  - `"updated_at"`

- `"organization_ids[]": optional array of string`

  Filter to specific child organization identifiers. Omit to enumerate every child organization the key may read.

  maxItems: 500

- `page: optional string`

  Opaque pagination token from a previous response's `next_page` field. Pass this to retrieve the next page of results. Clients should treat this value as an opaque string and not attempt to parse or interpret its contents, as the format may change without notice.

- `"project_ids[]": optional array of string`

  Filter to the sessions of up to 10 projects. Takes only the ID of a project whose `is_coordinated` is true; any other project's ID is a 400. Also a 400 when the projects hold more than 5,000 sessions between them. Requires exactly one organization; cannot be combined with `user_ids[]`.

  maxItems: 10

- `updated_at: optional object`

  - `gt: optional string`

    Filter to sessions with transcript activity after this time, or shortly before it (RFC 3339 format). Requires `order_by=updated_at`.

    format: date-time

  - `gte: optional string`

    Filter to sessions with transcript activity at or after this time, or shortly before it (RFC 3339 format). Requires `order_by=updated_at`.

    format: date-time

- `"user_ids[]": optional array of string`

  Filter to sessions owned by specific users (max 10 per request). Agent-owned sessions are excluded when this filter is set.

  maxItems: 10

#### Headers

- `"anthropic-version": string`

  The version of the Claude API to use. Send an available version on every request. A request that sends any other value, including an empty one, returns a 400 error. This endpoint treats a request that omits this header as version `2023-06-01`; some other Compliance API endpoints return a 400 error instead.

  See [API versions](https://platform.claude.com/docs/en/api/versioning?sdk=http) for the available versions.

- `"x-api-key": optional string`

#### Returns

- `data: array of object`

  - `id: string`

    Remote session identifier

  - `agent_id: string or null`

    Identifier of the automated agent that owns the session. Null for user-owned sessions. At most one of `user` and `agent_id` is set.

  - `claude_project_id: string or null`

    ID of the project the session is bound to, as the projects endpoints return it. Null when the session has no project binding.

  - `created_at: string`

    When the session was created (RFC 3339, UTC)

    format: date-time

  - `organization_uuid: string`

    UUID of the organization the session belongs to

  - `product_surface: string or null`

    The Claude product the session was created from. Currently `cowork_remote`, for Cowork sessions started on claude.ai web or mobile, `claude_tag`, for Claude Tag sessions started in Slack, `claude_in_slack_legacy`, for sessions of the earlier Claude in Slack app, and `claude_projects`, for the sessions of a project whose `is_coordinated` is true. More values will appear as other surfaces launch, so treat any unrecognized value as an unclassified surface rather than an error. Null for sessions created before this field was recorded, for surfaces that do not stamp it, and for unrecognized tag values.

  - `scheduled_task_id: string or null`

    ID of the scheduled task whose run started the session, prefixed `trig_`. The task may no longer exist. Null when no task is recorded, even if a task started or ran in the session.

  - `scheduled_task_trigger: "api" or "github_event" or "on_demand" or "scheduled" or null`

    What started the scheduled task's run that created the session: its schedule (`scheduled`), a GitHub event (`github_event`), a call to the task's endpoint (`api`) or a request to run it now (`on_demand`). More values may be added. Set only on sessions returned as the user's chat. Null when not known, and always on the list endpoint.

    - `"api"`

    - `"github_event"`

    - `"on_demand"`

    - `"scheduled"`

  - `slack: object or null`

    A Claude Tag session's Slack conversation: the thread, channel or direct message that the session serves now, or null while that is a thread with no first message yet; otherwise the most recent thread that it served; otherwise the whole channel that it was created for. A whole direct message is not named once its session stops serving it. Null for a session whose `product_surface` is not `claude_tag`, for every session while the list is not narrowed to the products that it serves, and where no conversation is recorded, so null does not show that the session served none. It can change, or become null, while the session exists, and that alone does not move `updated_at`. Always null on the messages endpoint.

    - `channel_id: string`

      Slack's identifier of the channel, e.g. `C0456EFGH`, or of the direct message, e.g. `D0789JKLM`.

    - `thread_id: string or null`

      Slack's identifier of the thread: the `ts` of its first message, e.g. `1700000000.000100`, which Slack and the Activity Feed name `thread_ts`. It is unique only within `channel_id`. Null when the conversation is a whole channel or direct message.

    - `workspace_id: string or null`

      Slack's identifier of the workspace, e.g. `T0123ABCD`, or of the Slack Enterprise Grid, e.g. `E0123ABCD`, where the conversation is recorded under the Grid and not one of its workspaces. Some older workspace identifiers also begin with `E`. Null when neither is recorded.

  - `started_by_user: object or null`

    The user who initiated an agent-owned session (for example, by mentioning Claude in Slack or via a scheduled trigger). Null for user-owned sessions — where the session's `user` started it — and for agent sessions with no human initiator. For initiators no longer a member of an organization the key may read, the object is populated with `email_address` null.

    - `id: string`

      User identifier

    - `email_address: string or null`

      User's email address. Null when the user is no longer a member of an organization the key may read — `id` remains set so attribution is preserved. The messages endpoint does not resolve email addresses; this field is always null there.

  - `status: string`

    Session lifecycle state. One of `active`, `paused`, `archived`, or `failed` — the lifecycle states the owning product surface exposes — plus `pending`, a brief transient state that resolves before any transcript content exists. The list endpoint includes `pending`; the messages endpoint returns 404 for it. Deleted sessions are not returned on either endpoint. Treat unrecognized values as an unknown state rather than an error.

  - `tags: map[string]`

    The tags set on the session itself, as each tag key's text mapped to its value's text. Empty when the session has no tags, while it is in a project, or when its tags aren't served. It can also be empty for a session stored under a customer-managed key, or if the organization's data is kept for a limited time, so empty doesn't always mean that the session has no tags.

  - `updated_at: string`

    When the session was last modified (RFC 3339, UTC)

    format: date-time

  - `user: object or null`

    The user who owns the session. Null for sessions owned by an automated agent rather than a user. At most one of `user` and `agent_id` is set. For users no longer a member of an organization the key may read, the object is populated with `email_address` null.

    - `id: string`

      User identifier

    - `email_address: string or null`

      User's email address. Null when the user is no longer a member of an organization the key may read — `id` remains set so attribution is preserved. The messages endpoint does not resolve email addresses; this field is always null there.

- `next_page: string or null`

  Opaque page token; pass as `page` to retrieve the next page. Null when no rows exist after this page. Treat this value as opaque; do not parse or store it long-term, as the format may change without notice.

#### Example

```bash
curl https://api.anthropic.com/v1/compliance/apps/sessions/remote \
    -H 'anthropic-version: 2026-10-21' \
    -H "Authorization: Bearer $ANTHROPIC_COMPLIANCE_API_KEY"
```

##### Response (200)

```json
{
  "data": [
    {
      "id": "cse_01A0000000000000000000000",
      "organization_uuid": "00000000-0000-0000-0000-000000000000",
      "user": {
        "id": "user_01A0000000000000000000000",
        "email_address": "user@example.com"
      },
      "status": "active",
      "created_at": "2026-01-02T03:04:05.000000Z",
      "updated_at": "2026-01-02T03:04:05.000000Z",
      "product_surface": "cowork_remote",
      "claude_project_id": "claude_proj_01Nm7PqRsTuVwXyZaBcDeFgH",
      "scheduled_task_id": "trig_01A0000000000000000000000"
    }
  ],
  "next_page": "page_AAE..."
}
```

## Apps › Sessions › Remote › Messages

### Retrieve remote session messages

**GET** `/v1/compliance/apps/sessions/remote/{claude_remote_session_id}/messages`

Retrieve one remote session's transcript: user prompts, assistant
responses, and tool calls and results. Thinking blocks and images are
not included. Some notes for the assistant that Claude's apps add to a user's
message, without showing them to the user, are withheld: such a `text` block
is returned empty with `added_as_context: true`. Other added text is returned
in full.

For some products, a session is returned as the messages of the user's chat
instead. Message text that the product did not show the user is left out. See
`truncated` and `content_unavailable`. An entry can also stand for input
outside the chat, such as a task or a reaction. Of a voice call, only what was
saved to the chat is returned. Such a session can gain messages without its
`updated_at` changing, so read it again periodically.

Such a session can also hold the assistant's tool calls, whether or not the
user saw them. A call is an `assistant` entry with `tool_use` blocks, and has
the arguments that the assistant asked for, before any change by the user. Its
result is a `user` entry with `tool_result` blocks and `sent_by_user_id` null,
and can include sensitive data and other people's messages. A block whose
arguments or result are withheld has `truncated` true, and an `assistant`
entry with `content_unavailable` true can stand for withheld calls. Entries
with `role` `control` hold permission requests and answers. Calls and
approvals can be incomplete, and neither an `allow` nor a result proves that a
call ran.

Messages are returned oldest first by default; pass `order=desc` to
reverse. Pagination uses the same `page`/`next_page` scheme as the
list endpoint, with at most `limit` messages per page (default 100,
maximum 1000); keep paginating until `next_page` is null.
`tool_use_input_max_bytes` and `tool_result_max_bytes` cap how many
bytes of each tool-use input and each tool-result text item are
returned; a block shortened by either cap carries `truncated: true`.

The response embeds the session's metadata under `session` alongside
the paginated `data` array. On this endpoint `session.user.email_address`
and `session.started_by_user` are always null; read them from the list
endpoint instead.

Returns 404 while the session is still `pending`, for deleted sessions,
and for sessions outside the organizations the key may read. A
malformed session identifier returns 400.

Returns 403 with the `error_code` `organization_compliance_restricted` in
`error.details` when the session's organization, or the key's own
organization, has compliance settings that do not allow its remote
sessions to be read through the Compliance API. A retry does not help
until those settings change.

#### Path parameters

- `claude_remote_session_id: string`

  The remote session identifier (`cse_...`) to retrieve

#### Query parameters

- `limit: optional number`

  Maximum results (default: 100, max: 1000)

  default: 100, minimum: 1, maximum: 1000

- `order: optional "asc" or "desc"`

  Sort direction. `asc` (oldest-first) or `desc`.

  default: asc

  - `"asc"`

  - `"desc"`

- `page: optional string`

  Opaque pagination token from a previous response's `next_page` field. Pass this to retrieve the next page of results. Clients should treat this value as an opaque string and not attempt to parse or interpret its contents, as the format may change without notice.

- `tool_result_max_bytes: optional number`

  Truncate each text item inside a tool result to at most this many bytes (cut on a code-point boundary). Pass `-1` to request the server maximum. `0` is not a valid value.

  default: 10000, minimum: -1, maximum: 2147483647

- `tool_use_input_max_bytes: optional number`

  Truncate each tool-use input to at most this many bytes (cut on a code-point boundary so the result is valid UTF-8). Pass `-1` to request the server maximum. `0` is not a valid value.

  default: 10000, minimum: -1, maximum: 2147483647

#### Headers

- `"anthropic-version": string`

  The version of the Claude API to use. Send an available version on every request. A request that sends any other value, including an empty one, returns a 400 error. This endpoint treats a request that omits this header as version `2023-06-01`; some other Compliance API endpoints return a 400 error instead.

  See [API versions](https://platform.claude.com/docs/en/api/versioning?sdk=http) for the available versions.

- `"x-api-key": optional string`

#### Returns

- `data: array of object`

  Transcript turns for this page, ordered by transcript position. `created_at` is a commit timestamp and may tie or invert under concurrent writes; do not re-sort by it.

  - `id: string`

    Unique identifier for the message, e.g. `csev_abc123`

  - `content: array of Text or ToolUse or ToolResult or Control`

    Content blocks within the message

    - `Text object`

      Text content block.

      - `type: "text"`

        default: text

      - `added_as_context: boolean`

        True when the server recognized this text block, by its exact wording, as a note that a Claude app adds to a user's message for the assistant, and withheld it: `text` is then empty. The match is on the text alone, so it does not prove that an app wrote the block. False does not mean that the user typed the text: other added text, including some of the apps' notes, is exported in full. Always false on assistant messages.

        default: false

      - `text: string`

        Text content from the user or the assistant. Empty when the text is withheld: see `added_as_context`.

      - `truncated: boolean`

        True when `text` exceeded the server-defined maximum (approximately 1 MiB) and was shortened, or is Claude Code's placeholder for content too large to store. On a session that is returned as the messages of the user's chat, also true when part of the message is left out: for example its files, the words before an edit, or wording that an app added for the assistant. In such a `user` message, a paragraph that is exactly `[…]` can stand for words left out. Not every omission has one, and a user can type one, so read this field, not the mark. False does not show that the text is all that the assistant received.

        default: false

    - `ToolUse object`

      Tool invocation requested by the assistant.

      - `type: "tool_use"`

        default: tool_use

      - `id: string or null`

        Tool-use ID, e.g. 'toolu_01AbC...'

      - `input: string`

        Arguments passed to the tool, as a JSON-encoded string. May be shortened — see the `truncated` field

      - `name: string`

        Name of the tool invoked

      - `truncated: boolean`

        True when `input` was shortened. Pass `tool_use_input_max_bytes=-1` to request full content, subject to the server-side maximum. Also true when the arguments are withheld, whatever limit the request sets.

        default: false

    - `ToolResult object`

      Result returned by a tool invocation.

      - `type: "tool_result"`

        default: tool_result

      - `content: array of object`

        Text content returned by the tool. Non-text item types are omitted.

        - `type: "text"`

          default: text

        - `text: string`

          Text returned by the tool

      - `is_error: boolean`

        True when the tool reported an error

      - `name: string`

        Name of the tool that produced this result

      - `tool_use_id: string or null`

        ID of the tool_use block this result responds to

      - `truncated: boolean`

        True when one or more text items in `content` were shortened, or `content` is Claude Code's placeholder for content too large to store. Pass `tool_result_max_bytes=-1` to request the full content of shortened items, subject to the server-side maximum. Also true when the result is withheld, whatever limit the request sets.

        default: false

    - `Control object`

      A control event in a remote session, such as a permission request for a tool
      call, an answer to one, or a request about a tool call on the user's own computer.
      Carries identifiers and decisions only, not the tool's input or output. More
      values may be added to `subtype`, `decided_by`, `scope`, `reason`,
      `approval_basis`, `caller_permission_mode` and `code`.

      - `type: "control"`

        default: control

      - `approval_basis: string or null`

        For `remote_tool_call`: how the request was allowed. `attested` (the server matched the call to an approval from the user's Claude app), `carried` (it was sent as allowed on another basis, which does not show whether a person approved the call) or `ask` (it was not sent as allowed, which includes a request to decline a call or to say what became of it). Null when the server sent the request as the session wrote it; `decision` and `caller_permission_mode` are then null too.

      - `caller_permission_mode: string or null`

        For `remote_tool_call`: the permission mode that the server sent with the request, e.g. `default`, `plan` or `acceptEdits`. It can differ from the session's own. A session that bypasses permissions shows `auto` or a stricter mode.

      - `code: string or null`

        For `remote_tool_result`: why the server refused the request. `no_approval` (it found no approval that matches), `policy_refused` (a policy, setting or limit does not allow it), `trusted_device_required` (it did not confirm that the session is on a trusted device), `unbound` (it did not confirm that the session has a linked computer), `tool_host_no_live_grant`, `bind_surface` or `not_served` (it could not send the request by this route, and the session can have another), `serving_disabled` (it was not sending requests at the time, or the request was canceled), or `invalid_request` or `unsupported_protocol` (it could not read the request).

      - `decided_by: "none" or "service" or "user" or null`

        For `permission_response`: who answered. `user` (sent from the session owner's signed-in Claude app, which does not show that a person was present), `service` (Anthropic decided) or `none` (nobody answered). Null when not known.

        - `"none"`

        - `"service"`

        - `"user"`

      - `decision: "allow" or "deny" or null`

        For `permission_response`: `allow` or `deny`, or null when the server cannot tell what the answer decided. For `remote_tool_call`: `allow` when the request was sent as allowed, `deny` when the session reported that the call was declined, and otherwise null. Null on other events.

        - `"allow"`

        - `"deny"`

      - `host: string or null`

        For `remote_tool_call` and `remote_tool_result`: the name of the computer that the call was for, as the session reported it, or `unknown` on a `remote_tool_result` whose request named none.

      - `input_sha256: string or null`

        For `remote_tool_call`: a SHA-256 hash of the arguments sent with the request, in hexadecimal. Equal arguments have equal hashes. A request to say what became of a call may not have that call's arguments.

      - `reason: "error" or "expired" or "no_user_present" or 3 more or null`

        For `permission_response`: why the call was denied. `expired` (nobody answered in time), `no_user_present` (nobody was there to ask), `error` (the request could not be shown or answered), `policy` (a rule or setting refused the call), `stopped` (the turn was stopped) or `other`. Null on an allow, and when not known.

        - `"error"`

        - `"expired"`

        - `"no_user_present"`

        - `"other"`

        - `"policy"`

        - `"stopped"`

      - `replay: boolean or null`

        True on a copy of an earlier event. Null otherwise, or when not known.

      - `request_id: string or null`

        Identifier shared by a request and its answers. Null when not known or withheld.

      - `scope: "always" or "once" or "other" or 2 more or null`

        For `permission_response`: how far an allow reaches. `once` (this call), `session` (later calls of the tool in this session), `site` (later calls for one website), `always` (the user's other sessions too) or `other` (more than this call, in another way). Null on a deny, and when not known.

        - `"always"`

        - `"once"`

        - `"other"`

        - `"session"`

        - `"site"`

      - `subtype: string`

        `permission_request` (a request for permission to call a tool), `permission_response` (an answer to one), `remote_tool_call` (the server sent the user's computer a request to make a tool call, to decline it, or to say what became of it) or `remote_tool_result` (the server refused such a request). A call can have several of the last two, and none shows whether the computer ran it. A block with another value can have further fields. Keep it rather than treating it as an error.

      - `tool_name: string or null`

        Name of the tool the event concerns. On a `remote_tool_call`, it is the name on the computer, which can differ from the `tool_use` block's `name`. Null when not known or withheld.

      - `tool_use_id: string or null`

        ID of the `tool_use` block this event concerns, e.g. 'toolu_01AbC...'. That block may not be returned. Null when not known or withheld.

      - `truncated: boolean`

        Always false. Every content block has this field.

        default: false

  - `content_unavailable: boolean`

    True when the stored content could not be returned — it could not be decrypted, or it exceeded the server's per-event size bound. `content` is empty in that case; this distinguishes 'no content' from 'content withheld'. Also true on an entry that is not a message and stands in for stored records this endpoint does not return, and, on a session that is returned as the messages of the user's chat, on a message whose text is withheld and on an entry that stands for withheld tool calls.

    default: false

  - `created_at: string`

    When the message was recorded (RFC 3339, UTC)

    format: date-time

  - `delivery: PollEvent or SessionNotice or QueuedNotification or Unknown or null`

    Set on a message the session received outside its own turns, except as noted below; null on every other entry. This is the attribution for a delivered message: key on these fields, not on the message's first text line, which is written for people reading the transcript. An entry that holds several events has one text block per event; `delivery` describes the first event that names a sender. A delivered message whose content is withheld for size keeps its `delivery`. If its content could not be read, a `poll_event` has `delivery` null; other types carry only `type`, with every other field null, or, if stored before 2026-08-17 UTC, may have `delivery` null. Every value was recorded by the server when it delivered the message, never taken from the message text. More types may be added; treat a `type` you do not recognize as `unknown`.

    - `PollEvent object`

      An event delivered to the session, with or without a Poll tool call: another
      person's Slack message, another bot's post, a wake-up, or an event from a
      source the session subscribed to.

      - `type: "poll_event"`

        default: poll_event

      - `authority: "human_other" or "human_principal" or "peer_agent" or "world_event" or null`

        How the session treats the event, as the server classed it. It does not say who sent the event: a Claude session's Slack post is `world_event`. The values are `human_principal` (a person the server trusts to direct the session on its user's behalf), `human_other` (a person not treated as directing the session for this event), `peer_agent` (treated as another agent) and `world_event` (treated as something the session observed rather than was sent). Null when the server recorded none, or a class this version of the API does not list.

        - `"human_other"`

        - `"human_principal"`

        - `"peer_agent"`

        - `"world_event"`

      - `event_kind: string or null`

        What kind of event was delivered, for example `slack_message`.

      - `sender: SlackUser or SlackBot or SubscribedSource or 2 more or null`

        Who sent the event. Null when the server recorded no single sender: for example a wake-up, reactions from several people, or some bot posts.

        - `SlackUser object`

          A Slack user account: usually a person, though an app's bot user has one too.
          On an edit or deletion, it is the message's author.

          - `type: "slack_user"`

            default: slack_user

          - `user_id: string`

            The account's Slack user ID.

        - `SlackBot object`

          A bot on Slack.

          - `type: "slack_bot"`

            default: slack_bot

          - `bot_id: string`

            Its Slack ID.

        - `SubscribedSource object`

          A source the session subscribed to.

          - `type: "subscribed_source"`

            default: subscribed_source

          - `name: string`

            The source's name.

        - `Server object`

          The server itself sent the event.

          - `type: "server"`

            default: server

        - `Unknown object`

          A sender this version of the API does not describe yet.

          - `type: "unknown"`

            default: unknown

      - `sent_at: string or null`

        When the event was sent (RFC 3339, as the server recorded it): when the Slack message was posted, or when an event from a subscribed source was delivered. Null when the server recorded no time.

    - `SessionNotice object`

      A notice from another remote session or from the server.

      - `type: "session_notice"`

        default: session_notice

      - `notice_class: string or null`

        What kind of notice it is, for example `session_message`.

      - `sender_session_id: string or null`

        The sending remote session's identifier, prefixed `cse_`. Null when the server recorded no sender or the recorded sender is not a session identifier.

    - `QueuedNotification object`

      A notification placed in the session's notification queue, such as a
      pull-request comment, whether or not the session has read it.

      - `type: "queued_notification"`

        default: queued_notification

      - `origin: string or null`

        Where the notification came from, for example `github_webhook`.

      - `queued_at: string or null`

        When the notification was queued (RFC 3339, as the server recorded it). Null when the server recorded no time.

    - `Unknown object`

      A message delivered in a way this version of the API does not describe yet.

      - `type: "unknown"`

        default: unknown

  - `role: "assistant" or "control" or "user"`

    Entry role: `user`, `assistant`, or `control` for a control event, such as a permission request, an answer to one, or a request about a tool call on the user's own computer. A `control` entry can hold other blocks too.

    - `"assistant"`

    - `"control"`

    - `"user"`

  - `sent_by_user_id: string or null`

    Identifier of the human account that sent this turn on an agent-owned session. Often null on user-owned sessions, and null there does not mean that the session's `user` sent the turn. Can also be null on an agent-owned session, where several people may take part, when the turn cannot be attributed to one human account (for example, no sender was recorded). On an entry for a permission request or answer, set only where `decided_by` is `user`.

- `next_page: string or null`

  Opaque page token; pass as `page` to retrieve the next page. Null when no rows exist after this page. Treat this value as opaque; do not parse or store it long-term, as the format may change without notice.

- `session: object`

  Session metadata. `started_by_user`, `user.email_address`, `claude_project_id`, and `slack` are always null on this endpoint.

  - `id: string`

    Remote session identifier

  - `agent_id: string or null`

    Identifier of the automated agent that owns the session. Null for user-owned sessions. At most one of `user` and `agent_id` is set.

  - `claude_project_id: string or null`

    ID of the project the session is bound to, as the projects endpoints return it. Null when the session has no project binding.

  - `created_at: string`

    When the session was created (RFC 3339, UTC)

    format: date-time

  - `organization_uuid: string`

    UUID of the organization the session belongs to

  - `product_surface: string or null`

    The Claude product the session was created from. Currently `cowork_remote`, for Cowork sessions started on claude.ai web or mobile, `claude_tag`, for Claude Tag sessions started in Slack, `claude_in_slack_legacy`, for sessions of the earlier Claude in Slack app, and `claude_projects`, for the sessions of a project whose `is_coordinated` is true. More values will appear as other surfaces launch, so treat any unrecognized value as an unclassified surface rather than an error. Null for sessions created before this field was recorded, for surfaces that do not stamp it, and for unrecognized tag values.

  - `scheduled_task_id: string or null`

    ID of the scheduled task whose run started the session, prefixed `trig_`. The task may no longer exist. Null when no task is recorded, even if a task started or ran in the session.

  - `scheduled_task_trigger: "api" or "github_event" or "on_demand" or "scheduled" or null`

    What started the scheduled task's run that created the session: its schedule (`scheduled`), a GitHub event (`github_event`), a call to the task's endpoint (`api`) or a request to run it now (`on_demand`). More values may be added. Set only on sessions returned as the user's chat. Null when not known, and always on the list endpoint.

    - `"api"`

    - `"github_event"`

    - `"on_demand"`

    - `"scheduled"`

  - `slack: object or null`

    A Claude Tag session's Slack conversation: the thread, channel or direct message that the session serves now, or null while that is a thread with no first message yet; otherwise the most recent thread that it served; otherwise the whole channel that it was created for. A whole direct message is not named once its session stops serving it. Null for a session whose `product_surface` is not `claude_tag`, for every session while the list is not narrowed to the products that it serves, and where no conversation is recorded, so null does not show that the session served none. It can change, or become null, while the session exists, and that alone does not move `updated_at`. Always null on the messages endpoint.

    - `channel_id: string`

      Slack's identifier of the channel, e.g. `C0456EFGH`, or of the direct message, e.g. `D0789JKLM`.

    - `thread_id: string or null`

      Slack's identifier of the thread: the `ts` of its first message, e.g. `1700000000.000100`, which Slack and the Activity Feed name `thread_ts`. It is unique only within `channel_id`. Null when the conversation is a whole channel or direct message.

    - `workspace_id: string or null`

      Slack's identifier of the workspace, e.g. `T0123ABCD`, or of the Slack Enterprise Grid, e.g. `E0123ABCD`, where the conversation is recorded under the Grid and not one of its workspaces. Some older workspace identifiers also begin with `E`. Null when neither is recorded.

  - `started_by_user: object or null`

    The user who initiated an agent-owned session (for example, by mentioning Claude in Slack or via a scheduled trigger). Null for user-owned sessions — where the session's `user` started it — and for agent sessions with no human initiator. For initiators no longer a member of an organization the key may read, the object is populated with `email_address` null.

    - `id: string`

      User identifier

    - `email_address: string or null`

      User's email address. Null when the user is no longer a member of an organization the key may read — `id` remains set so attribution is preserved. The messages endpoint does not resolve email addresses; this field is always null there.

  - `status: string`

    Session lifecycle state. One of `active`, `paused`, `archived`, or `failed` — the lifecycle states the owning product surface exposes — plus `pending`, a brief transient state that resolves before any transcript content exists. The list endpoint includes `pending`; the messages endpoint returns 404 for it. Deleted sessions are not returned on either endpoint. Treat unrecognized values as an unknown state rather than an error.

  - `tags: map[string]`

    The tags set on the session itself, as each tag key's text mapped to its value's text. Empty when the session has no tags, while it is in a project, or when its tags aren't served. It can also be empty for a session stored under a customer-managed key, or if the organization's data is kept for a limited time, so empty doesn't always mean that the session has no tags.

  - `updated_at: string`

    When the session was last modified (RFC 3339, UTC)

    format: date-time

  - `user: object or null`

    The user who owns the session. Null for sessions owned by an automated agent rather than a user. At most one of `user` and `agent_id` is set. For users no longer a member of an organization the key may read, the object is populated with `email_address` null.

    - `id: string`

      User identifier

    - `email_address: string or null`

      User's email address. Null when the user is no longer a member of an organization the key may read — `id` remains set so attribution is preserved. The messages endpoint does not resolve email addresses; this field is always null there.

#### Example

```bash
curl https://api.anthropic.com/v1/compliance/apps/sessions/remote/$CLAUDE_REMOTE_SESSION_ID/messages \
    -H 'anthropic-version: 2026-10-21' \
    -H "Authorization: Bearer $ANTHROPIC_COMPLIANCE_API_KEY"
```

##### Response (200)

```json
{
  "data": [
    {
      "id": "id",
      "content": [
        {
          "added_as_context": true,
          "text": "text",
          "truncated": true,
          "type": "text"
        }
      ],
      "content_unavailable": true,
      "created_at": "2019-12-27T18:11:19.117Z",
      "delivery": {
        "authority": "human_other",
        "event_kind": "event_kind",
        "sender": {
          "type": "slack_user",
          "user_id": "user_id"
        },
        "sent_at": "sent_at",
        "type": "poll_event"
      },
      "role": "assistant",
      "sent_by_user_id": "sent_by_user_id"
    }
  ],
  "next_page": "next_page",
  "session": {
    "id": "id",
    "agent_id": "agent_id",
    "claude_project_id": "claude_project_id",
    "created_at": "2019-12-27T18:11:19.117Z",
    "organization_uuid": "organization_uuid",
    "product_surface": "product_surface",
    "scheduled_task_id": "scheduled_task_id",
    "scheduled_task_trigger": "api",
    "slack": {
      "channel_id": "channel_id",
      "thread_id": "thread_id",
      "workspace_id": "workspace_id"
    },
    "started_by_user": {
      "id": "id",
      "email_address": "email_address"
    },
    "status": "status",
    "tags": {
      "foo": "string"
    },
    "updated_at": "2019-12-27T18:11:19.117Z",
    "user": {
      "id": "id",
      "email_address": "email_address"
    }
  }
}
```

## Apps › Code › Artifacts

### List Code Artifacts

**GET** `/v1/compliance/apps/code/artifacts`

List Artifacts owned by organizations under the parent organization.

Results are sorted by Artifact identifier. Pages may be short or empty
while `next_page` is still set — continue until `next_page` is absent.
Artifacts are sorted by identifier (not creation time): an Artifact
published during an export may land before the cursor and be omitted, so
for a point-in-time-complete export re-enumerate after publishing
quiesces.

Artifacts that have been permanently deleted or removed by data
retention are not returned, and neither are Artifacts owned by a
since-deleted child organization. Artifacts listed in a chat message's
`artifacts` field are a separate resource and are not returned here;
download those with
`GET /v1/compliance/apps/artifacts/{artifact_version_id}/content`.

#### Query parameters

- `limit: optional number`

  Maximum results (default: 20, max: 100)

  default: 20, minimum: 1, maximum: 100

- `"organization_ids[]": optional array of string`

  Filter by organization IDs (accepts `org_...` or organization UUID, up to 500). Enumerate IDs via `GET /v1/compliance/organizations`.

  maxItems: 500

- `page: optional string`

  Opaque pagination token from a previous response's `next_page` field. Pass this to retrieve the next page of results. Clients should treat this value as an opaque string and not attempt to parse or interpret its contents, as the format may change without notice.

- `updated_at: optional object`

  - `gt: optional string`

    Return only Artifacts updated after this time (RFC 3339 format). See `updated_at.gte` for the completeness caveat.

    format: date-time

  - `gte: optional string`

    Return only Artifacts updated at or after this time (RFC 3339 format). Time filters match an eventually-consistent index and Artifacts published before this field was recorded never match — omit the time filter for compliance-complete enumeration. For incremental export, apply a generous overlap margin between windows and dedupe by `id`: adjacent tiling silently misses items whose index update lagged their publish. Folder changes, such as sharing or unsharing a folder or moving an Artifact or folder, can change `read_mode` without changing `updated_at`, so time filters do not pick up those changes. To see an Artifact's current `read_mode`, omit the time filter.

    format: date-time

  - `lt: optional string`

    Return only Artifacts updated before this time (RFC 3339 format). Multiple time operators are AND-ed to the tightest bound. See `updated_at.gte` for the completeness caveat.

    format: date-time

  - `lte: optional string`

    Return only Artifacts updated at or before this time (RFC 3339 format). See `updated_at.gte` for the completeness caveat.

    format: date-time

- `"user_ids[]": optional array of string`

  Filter by owner user IDs (up to 200). Enumerate IDs via `GET /v1/compliance/organizations/{org_uuid}/users`.

  maxItems: 200

#### Headers

- `"anthropic-version": string`

  The version of the Claude API to use. Send an available version on every request. A request that sends any other value, including an empty one, returns a 400 error. This endpoint treats a request that omits this header as version `2023-06-01`; some other Compliance API endpoints return a 400 error instead.

  See [API versions](https://platform.claude.com/docs/en/api/versioning?sdk=http) for the available versions.

- `"x-api-key": optional string`

#### Returns

- `data: array of object`

  Page of Artifacts

  - `id: string`

    Artifact identifier (tagged ID)

  - `artifact_type: "claude_dashboards" or "claude_design" or "claude_design_systems" or 6 more`

    Which kind of Artifact this is: `code` for a page or site that was not made from an Artifact type, whichever Claude product it came from (for example Claude Code, chat or Cowork), or the built-in Artifact type it was made from — `claude_docs` (Claude Docs), `claude_slides` (Slides), `claude_design` (Design), `claude_design_systems` (a design system), `claude_motion` (Motion), `claude_dashboards` (Dashboards) or `claude_sheets` (Claude Sheets). `other` is an Artifact made from a built-in type this list does not name yet.

    - `"claude_dashboards"`

    - `"claude_design"`

    - `"claude_design_systems"`

    - `"claude_docs"`

    - `"claude_motion"`

    - `"claude_sheets"`

    - `"claude_slides"`

    - `"code"`

    - `"other"`

  - `name: string or null`

    The Artifact's current title, or null if none is recorded. Unlike `versions[].name`, it never falls back to a version identifier. It holds the title even when `versions` is empty, which is the case for a Claude Doc or a Claude Sheet. If nobody has named the Artifact, it can be a default title. It can differ from the title of the version that `published_version_id` names, and a Doc's title can differ from the first heading in its export.

  - `organization_uuid: string`

    Organization UUID this Artifact belongs to

  - `owner_user_id: string or null`

    Artifact owner's user identifier (tagged ID), or null for Artifacts published by an agent session rather than a user account. When set, it survives after the owner's account is deleted or the owner leaves every organization under the parent.

  - `published_version_id: string or null`

    Identifier of the version a non-owner viewer would render when `read_mode` permits them — the version the owner has pinned for non-owner readers if one is pinned, otherwise the owner's latest. When `read_mode` is `owner` no non-owner renders any version; the field still reports which version would be served were read_mode widened. Null for a Claude Doc or a Claude Sheet; see `versions`.

  - `read_mode: "org" or "owner" or "public" or "users"`

    Who can view this Artifact: only its owner, a named set of users, every member of its organization, or anyone on the internet (`public`)

    - `"org"`

    - `"owner"`

    - `"public"`

    - `"users"`

  - `updated_at: string or null`

    Artifact last update timestamp, or null for Artifacts published before this field was recorded

    format: date-time

  - `user: object or null`

    Artifact owner with email, or null if the Artifact was published by an agent session, the owner's account has been deleted, or the owner is no longer a member of an organization the key may read

    - `id: string`

      User identifier (tagged ID)

    - `email_address: string`

      User's email address

  - `versions: array of object`

    Up to roughly 20 most-recently-published versions of this Artifact (older versions are not retained). Metadata only — use `GET /v1/compliance/apps/code/artifacts/{artifact_id}/versions/{version_id}` to download a version's content. Empty for a Claude Doc or a Claude Sheet, because their versions hold only the web page that displays them, not the Doc's text or the Sheet's data. Download a Doc's text or a Sheet's data with `GET /v1/compliance/apps/code/artifacts/{artifact_id}/content?multi_file_format=zip`.

    - `id: string`

      Opaque version identifier

    - `created_at: string or null`

      When this version was published

      format: date-time

    - `name: string`

      Artifact title at this version. Falls back to the version identifier when the title for an older version is no longer retained.

- `has_more: boolean`

  Whether `next_page` is set. May be true for a page whose next page is empty — continue until `next_page` is absent.

- `next_page: string or null`

  Token to retrieve the next page. Use this as the 'page' parameter in your next request

#### Example

```bash
curl https://api.anthropic.com/v1/compliance/apps/code/artifacts \
    -H 'anthropic-version: 2026-10-21' \
    -H "Authorization: Bearer $ANTHROPIC_COMPLIANCE_API_KEY"
```

##### Response (200)

```json
{
  "data": [
    {
      "id": "cart_01Tu9VwXyZaBcDeFgHiJkLmN",
      "artifact_type": "code",
      "name": "Team dashboard",
      "organization_uuid": "a1b2c3d4-e5f6-4789-a012-3456789abcde",
      "owner_user_id": "user_01WxYzAbCdEfGhJkMnPqRsTu",
      "published_version_id": "1741803761-9f3a",
      "read_mode": "org",
      "updated_at": "2025-03-14T09:05:17.456789Z",
      "user": {
        "id": "user_01WxYzAbCdEfGhJkMnPqRsTu",
        "email_address": "jane.doe@example.com"
      },
      "versions": [
        {
          "id": "1741803761-9f3a",
          "created_at": "2025-03-12T18:22:41.123456Z",
          "name": "Team dashboard"
        }
      ]
    }
  ],
  "has_more": true,
  "next_page": "cGFnZV90b2tlbl9leGFtcGxlXzE3MzQ1Njc4OTA="
}
```

### Download Code Artifact Version Content

**GET** `/v1/compliance/apps/code/artifacts/{artifact_id}/versions/{version_id}`

Streams the content of one version of an Artifact as the response body, in chunks with no `Content-Length`. With `multi_file_format=zip`, a version with more than one file, other than a Claude Doc's or a Claude Sheet's (an Artifact whose `artifact_type` is `claude_docs` or `claude_sheets`), comes back as a ZIP archive of its files.

Some Artifacts keep content outside their versions' files, such as data saved while people use them and files uploaded separately from a version. A download of a version does not include that content, and a ZIP archive's index, `files.json`, does not list it.

Headers: `Content-Type` (`application/zip` for a ZIP archive, otherwise the stored MIME type), `Content-Disposition: attachment; filename*=utf-8''<name>` (RFC 5987), `Cache-Control: no-store, private` and, when available, `Content-MD5` (base64). `<name>` is `{artifact_id}-{version_id}.zip` for a ZIP archive, otherwise `{artifact_id}-{version_id}.txt`, whatever the content is. `Content-MD5` is only on a single file stored uncompressed, so it is never on a ZIP archive. Check the body against it when present.

Errors specific to this download:

- `404`: the Artifact doesn't exist or the API key cannot read it, or the version is no longer kept. Older versions are dropped as new ones are published, so list the Artifact's versions again. You also get this when the organization's customer-managed encryption key can't be used. Retry once the key can be used again.
- `503`: the content can't be served right now, for example because its upload is still in progress or was abandoned. Retry with backoff.
- `422` with `error.details.error_code` `multi_file_unavailable`: the version cannot be returned as a single file, for example because it has more than one file. Add `multi_file_format=zip` when the error's message says to. A Claude Doc's or a Claude Sheet's version with more than one file gets this error with or without `multi_file_format=zip`, because it holds only the web page that displays the Doc or the Sheet. Download the Doc's text or the Sheet's data with `GET /v1/compliance/apps/code/artifacts/{artifact_id}/content?multi_file_format=zip`.
- `422` with `file_set_unavailable`: the request sets `multi_file_format=zip`, the version has more than one file, and one of them has a path the API cannot export. Do not retry.

An error after the download has started stops the body early, with the `200` status already sent. For example, this happens when a file stored compressed is too large once decompressed. A download that runs past a time limit stops the same way, so a large ZIP archive can end early, for example on a slow connection. For a single file with no `Content-MD5`, the only sign is a transfer that aborts before its last chunk, so treat a download that aborts this way as failed.

A ZIP archive of a version's files holds one top-level folder, named for the Artifact and version. That folder holds an index, `files.json`, and, under `files/`, the version's files that the archive includes. The index is written last, so treat an archive as incomplete if it cannot be opened or has no `files.json` in its top-level folder.

An archive can leave out some of the version's files, even all of them, and the response is still a `200`. Read `files` and `omitted_files` in the index to see which of them the archive holds and which it leaves out. An archive that holds no file has no `files/` folder. An Artifact can also keep content outside the version's files, and neither field shows when that is left out.

`files.json` includes these fields:

- `artifact_id`: the Artifact ID, as in the request.
- `version_id`: the version ID, as in the request.
- `title`: the title of the version in the archive, or that version's ID when no title is kept.
- `created_at`: when the version was published (RFC 3339, UTC), or null when that is not known.
- `files`: one entry for each file under `files/`, with `original_path` (the file's path in the version), `exported_as` (its path in the archive), `sha256` (lowercase hex), `size_bytes` (before compression) and `mime_type`. `exported_as` is the top-level folder, then `files/`, then `original_path`. A name that could not be saved or opened safely on every operating system is changed. Use `exported_as`, not `original_path`, to find a file in the archive.
- `omitted_files`: the version's files left out of the archive, each with `original_path`, `sha256`, `size_bytes` and `mime_type`. Some Artifacts are made from an Artifact type, which is itself an Artifact and holds files shared by everything made from it, such as the app that displays every Slides deck. Those shared files can be left out when an organization other than the Artifact's owns the type, as Anthropic does for its built-in types, or when the type has access rules the API does not recognize. Any other file the version points to in another Artifact can also be left out.

`files` and `omitted_files` together list at most 21,000 files, none over 32 MiB, and the `size_bytes` of the files in `files` add up to at most 1 GiB.

#### Path parameters

- `artifact_id: string`

  The Artifact ID (tagged ID, e.g., cart_abc123)

- `version_id: string`

  Opaque version identifier from the Artifact's `versions` list

#### Query parameters

- `multi_file_format: optional string`

  Set to `zip`, its only value, to ask for a ZIP archive with an index, `files.json`, when a version cannot be returned as a single file, such as when it has more than one file. Any other version can still come back as a single file, so check whether the file name in `Content-Disposition` ends in `.zip`. A Claude Doc's or a Claude Sheet's version never comes back as a ZIP.

#### Headers

- `"anthropic-version": string`

  The version of the Claude API to use. Send an available version on every request. A request that sends any other value, including an empty one, returns a 400 error. This endpoint treats a request that omits this header as version `2023-06-01`; some other Compliance API endpoints return a 400 error instead.

  See [API versions](https://platform.claude.com/docs/en/api/versioning?sdk=http) for the available versions.

- `"x-api-key": optional string`

#### Example

```bash
curl https://api.anthropic.com/v1/compliance/apps/code/artifacts/$ARTIFACT_ID/versions/$VERSION_ID \
    -H 'anthropic-version: 2026-10-21' \
    -H "Authorization: Bearer $ANTHROPIC_COMPLIANCE_API_KEY"
```

### Download Code Artifact Content

**GET** `/v1/compliance/apps/code/artifacts/{artifact_id}/content`

Streams an Artifact's current content as the response body, in chunks with no `Content-Length`.

For a Claude Doc (an Artifact whose `artifact_type` is `claude_docs`), the request must set `multi_file_format=zip`, and the content is the Doc's text as a ZIP archive of Word files. That ZIP has no `files.json`. It holds one Word file per text tab, in tab order, named `NN-<tab id>.docx`, where `NN` counts from `01`. A Doc with one text tab gets one file, `01-document.docx`.

For a Claude Sheet (an Artifact whose `artifact_type` is `claude_sheets`), the request must set `multi_file_format=zip` too, and the content is the Sheet's data as a ZIP archive that holds one .xlsx file, named `01-<id>.xlsx`, where `<id>` is an opaque identifier. The file has all of the Sheet's tabs and, when the Sheet has dropdowns, one more hidden tab that lists their options. It leaves out charts, conditional formatting and comments, among other things. A formula that an .xlsx file cannot hold is written as its result. If the Sheet's formulas cannot be calculated in time, every formula comes with `#VALUE!` in place of its result. That ZIP has no `files.json` either.

For any other Artifact, the download is of the latest version. With `multi_file_format=zip`, when the latest version has more than one file, it comes back as a ZIP archive of its files. Some Artifacts keep content outside their versions' files, such as data saved while people use them and files uploaded separately from a version. A single file does not include that content. A ZIP archive of a version's files includes it only if its index, `files.json`, lists it.

Headers: `Content-Type` (`application/zip` for a ZIP archive, otherwise the stored MIME type), `Content-Disposition: attachment; filename*=utf-8''<name>` (RFC 5987), `Cache-Control: no-store, private` and, when available, `Content-MD5` (base64). `<name>` is `{artifact_id}.zip` for a ZIP archive, otherwise `{artifact_id}.txt`, whatever the content is. `Content-MD5` is always on a Claude Doc's or a Claude Sheet's ZIP, only on a single file stored uncompressed, and never on a ZIP archive of a version's files. Check the body against it when present.

Errors specific to this download:

- `404`: the Artifact doesn't exist, or the API key cannot read it.
- `400` with `error.details.error_code` `cmek_key_disabled`: the organization's customer-managed encryption key can't be used, for example because it is disabled or revoked. Retry once the key can be used again.
- `503`: the content can't be produced right now. Wait the number of seconds in the `Retry-After` header, or retry with backoff when it is absent.
- `422` with `multi_file_unavailable`: the Artifact is a Claude Doc or a Claude Sheet and the request does not set `multi_file_format=zip`, or the latest version cannot be returned as a single file. Add the parameter when the error's message says to.
- `422` with `file_set_unavailable`: the request sets `multi_file_format=zip`, the Artifact is neither a Claude Doc nor a Claude Sheet, and one of the latest version's files has a path the API cannot export. Do not retry.
- `422` with `document_unavailable`: Claude Docs has no document it can export for the Doc, for example because it has no text tab or is in the trash. For a Claude Sheet, nothing can be returned as an .xlsx file, for example because the Sheet is in the trash. Retrying will not help unless that changes.
- `422` with `document_too_large`: the Doc's or the Sheet's export is over 16 MiB. Do not retry.
- `422` with `cmek_org_unsupported`: the organization uses customer-managed encryption keys and the export can't be served for it right now. Try again later, and contact Anthropic support if this continues.

An error after the download has started stops the body early, with the `200` status already sent. For example, this happens when a file stored compressed is too large once decompressed. A download that runs past a time limit stops the same way, so a large ZIP archive can end early, for example on a slow connection. For a single file with no `Content-MD5`, the only sign is a transfer that aborts before its last chunk, so treat a download that aborts this way as failed.

A ZIP archive of a version's files holds one top-level folder, named for the Artifact. That folder holds an index, `files.json`, and, under `files/`, the version's files that the archive includes. The index is written last, so treat an archive as incomplete if it cannot be opened or has no `files.json` in its top-level folder.

An archive can leave out some of the version's files, even all of them, and the response is still a `200`. Read `files` and `omitted_files` in the index to see which of them the archive holds and which it leaves out. An archive that holds no file has no `files/` folder. An Artifact can also keep content outside the version's files, and neither field shows when that is left out.

`files.json` includes these fields:

- `artifact_id`: the Artifact ID, as in the request.
- `version_id`: null.
- `title`: the title of the version in the archive, or that version's ID when no title is kept.
- `created_at`: when the version was published (RFC 3339, UTC), or null when that is not known.
- `files`: one entry for each file under `files/`, with `original_path` (the file's path in the version), `exported_as` (its path in the archive), `sha256` (lowercase hex), `size_bytes` (before compression) and `mime_type`. `exported_as` is the top-level folder, then `files/`, then `original_path`. A name that could not be saved or opened safely on every operating system is changed. Use `exported_as`, not `original_path`, to find a file in the archive.
- `omitted_files`: the version's files left out of the archive, each with `original_path`, `sha256`, `size_bytes` and `mime_type`. Some Artifacts are made from an Artifact type, which is itself an Artifact and holds files shared by everything made from it, such as the app that displays every Slides deck. Those shared files can be left out when an organization other than the Artifact's owns the type, as Anthropic does for its built-in types, or when the type has access rules the API does not recognize. Any other file the version points to in another Artifact can also be left out.

`files` and `omitted_files` together list at most 21,000 files, none over 32 MiB, and the `size_bytes` of the files in `files` add up to at most 1 GiB.

For a Claude Data dashboard (`claude_dashboards`) or a Claude Motion film (`claude_motion`), the ZIP archive also has the Artifact's content. For a dashboard, that is its page, its queries, the rows that editors saved and saved query results. For a film, that is its code, its text, the changes that editors made and a list of its media files. The content is in `files/_data.jsonl`, with one JSON object per line, each with a `type`:

- A `record` line has `collection`, `key` and `data`.
- The `end` line comes last and has `whole`.

The file is cut short at 30 MiB, at about 10,000 records or after a time limit, and the response is still a `200`. A dashboard's saved query results are cut first, then its saved rows. A film's list of media files is cut first, then its code and editors' changes. If records may be missing, the file is named `files/_data.partial.jsonl` and `whole` is `false`. These limits can change.

The file has only the current content, which can change without a new version. It omits earlier versions, a dashboard's drafts and a film's other variants. It can hold material that a film doesn't show.

It also omits uploaded files, although a record can hold an uploaded file's address or a small image, font or sound. It omits each person's private content, other organizations' saved results and any collection that the app doesn't export. Records can identify people. Saved query results contain rows fetched with one member's access to a data source. The format of `collection`, `key` and `data` is app-specific and can change without notice. Ignore unknown types and fields.

#### Path parameters

- `artifact_id: string`

  The Artifact ID (tagged ID, e.g., cart_abc123)

#### Query parameters

- `multi_file_format: optional string`

  Set to `zip`, its only value. A Claude Doc downloads only this way, as a ZIP archive of Word files, one per text tab. So does a Claude Sheet, as a ZIP archive that holds one .xlsx file. For any other Artifact, when the latest version has more than one file, it comes back as a ZIP archive of its files with an index, `files.json`. Otherwise the latest version can still come back as a single file, so check whether the file name in `Content-Disposition` ends in `.zip`.

#### Headers

- `"anthropic-version": string`

  The version of the Claude API to use. Send an available version on every request. A request that sends any other value, including an empty one, returns a 400 error. This endpoint treats a request that omits this header as version `2023-06-01`; some other Compliance API endpoints return a 400 error instead.

  See [API versions](https://platform.claude.com/docs/en/api/versioning?sdk=http) for the available versions.

- `"x-api-key": optional string`

#### Example

```bash
curl https://api.anthropic.com/v1/compliance/apps/code/artifacts/$ARTIFACT_ID/content \
    -H 'anthropic-version: 2026-10-21' \
    -H "Authorization: Bearer $ANTHROPIC_COMPLIANCE_API_KEY"
```

### Delete Code Artifact

**DELETE** `/v1/compliance/apps/code/artifacts/{artifact_id}`

Permanently deletes a Code Artifact and all its versions. This is a
destructive operation that cannot be undone. A 200 response means the
deletion is initiated and the Artifact is claimed; content removal
completes asynchronously.

Returns 404 for Artifacts that don't exist or belong to another parent
organization. Returns 404 on a repeated delete of an already-deleted
Artifact. Returns 403 with error code `deletion_not_allowed` in place of the 404
when the server cannot delete in every organization that the key reaches.

#### Path parameters

- `artifact_id: string`

  The Artifact ID (tagged ID, e.g., cart_abc123)

#### Headers

- `"anthropic-version": string`

  The version of the Claude API to use. Send an available version on every request. A request that sends any other value, including an empty one, returns a 400 error. This endpoint treats a request that omits this header as version `2023-06-01`; some other Compliance API endpoints return a 400 error instead.

  See [API versions](https://platform.claude.com/docs/en/api/versioning?sdk=http) for the available versions.

- `"x-api-key": optional string`

#### Returns

- `type: "code_artifact_deleted"`

  Constant string confirming deletion

  default: code_artifact_deleted

- `code_artifact_id: string`

  The ID of the Artifact that was deleted

- `id: string`

  **Deprecated**: Use `code_artifact_id` instead; `id` always has the same value.

  Use `code_artifact_id` instead; it has the same value.

#### Example

```bash
curl https://api.anthropic.com/v1/compliance/apps/code/artifacts/$ARTIFACT_ID \
    -X DELETE \
    -H 'anthropic-version: 2026-10-21' \
    -H "Authorization: Bearer $ANTHROPIC_COMPLIANCE_API_KEY"
```

##### Response (200)

```json
{
  "code_artifact_id": "cart_xyz789",
  "id": "cart_xyz789",
  "type": "code_artifact_deleted"
}
```