---
title: Artifacts
url: https://platform.claude.com/docs/en/api/compliance/apps/artifacts
---

# Artifacts

## Get artifact metadata

**GET** `/v1/compliance/apps/artifacts/{artifact_version_id}`

Returns metadata for an artifact version, without the content body.

Use the sibling `/content` endpoint to fetch the artifact text. The
`md5` and `size_bytes` fields here are computed over the UTF-8
encoding of that text, so a DLP consumer can dedupe or match hashes
without downloading every artifact.

### Path parameters

- `artifact_version_id: string`

  The artifact version ID (tagged ID, e.g., claude_artifact_version_abc123)

### Headers

- `"anthropic-version": string`

  The version of the Claude API to use. Send an available version on every request. A request that sends any other value, including an empty one, returns a 400 error. This endpoint treats a request that omits this header as version `2023-06-01`; some other Compliance API endpoints return a 400 error instead.

  See [API versions](https://platform.claude.com/docs/en/api/versioning?sdk=http) for the available versions.

- `"x-api-key": optional string`

### Returns

- `id: string`

  Artifact ID e.g. 'claude_artifact_abc123'

- `artifact_type: string or null`

  MIME-like artifact type e.g. 'application/vnd.ant.code'

- `claude_chat_id: string`

  The chat this artifact belongs to

- `created_at: string`

  Artifact version creation timestamp

  format: date-time

- `md5: string`

  Lowercase hex MD5 of the artifact content (UTF-8 encoded). Matches the `content` field returned by the sibling `/content` endpoint.

- `size_bytes: number`

  Size in bytes of the artifact content (UTF-8 encoded)

- `title: string or null`

  Artifact title

- `version_id: string`

  Artifact version ID e.g. 'claude_artifact_version_abc123'

### Example

```bash
curl https://api.anthropic.com/v1/compliance/apps/artifacts/$ARTIFACT_VERSION_ID \
    -H 'anthropic-version: 2026-10-21' \
    -H "Authorization: Bearer $ANTHROPIC_COMPLIANCE_API_KEY"
```

#### Response (200)

```json
{
  "id": "id",
  "artifact_type": "artifact_type",
  "claude_chat_id": "claude_chat_id",
  "created_at": "2019-12-27T18:11:19.117Z",
  "md5": "md5",
  "size_bytes": 0,
  "title": "title",
  "version_id": "version_id"
}
```

## Download artifact content

**GET** `/v1/compliance/apps/artifacts/{artifact_version_id}/content`

Download the content of an artifact version for compliance purposes.

Returns the full text content of the artifact version.

### Path parameters

- `artifact_version_id: string`

  The artifact version ID (tagged ID, e.g., claude_artifact_version_abc123)

### Headers

- `"anthropic-version": string`

  The version of the Claude API to use. Send an available version on every request. A request that sends any other value, including an empty one, returns a 400 error. This endpoint treats a request that omits this header as version `2023-06-01`; some other Compliance API endpoints return a 400 error instead.

  See [API versions](https://platform.claude.com/docs/en/api/versioning?sdk=http) for the available versions.

- `"x-api-key": optional string`

### Example

```bash
curl https://api.anthropic.com/v1/compliance/apps/artifacts/$ARTIFACT_VERSION_ID/content \
    -H 'anthropic-version: 2026-10-21' \
    -H "Authorization: Bearer $ANTHROPIC_COMPLIANCE_API_KEY"
```

## Domain types

### Artifact Retrieve Response

- `ArtifactRetrieveResponse object`

  Artifact version metadata for GET /v1/compliance/apps/artifacts/{artifact_version_id}.

  Returns metadata only. Use the sibling `/content` endpoint to fetch the
  artifact body.

  - `id: string`

    Artifact ID e.g. 'claude_artifact_abc123'

  - `artifact_type: string or null`

    MIME-like artifact type e.g. 'application/vnd.ant.code'

  - `claude_chat_id: string`

    The chat this artifact belongs to

  - `created_at: string`

    Artifact version creation timestamp

    format: date-time

  - `md5: string`

    Lowercase hex MD5 of the artifact content (UTF-8 encoded). Matches the `content` field returned by the sibling `/content` endpoint.

  - `size_bytes: number`

    Size in bytes of the artifact content (UTF-8 encoded)

  - `title: string or null`

    Artifact title

  - `version_id: string`

    Artifact version ID e.g. 'claude_artifact_version_abc123'