---
title: Artifacts
url: https://platform.claude.com/docs/en/api/compliance/apps/code/artifacts
---

# Artifacts

## List Code Artifacts

**GET** `/v1/compliance/apps/code/artifacts`

List Artifacts owned by organizations under the parent organization.

Results are sorted by Artifact identifier. Pages may be short or empty
while `next_page` is still set — continue until `next_page` is absent.
Artifacts are sorted by identifier (not creation time): an Artifact
published during an export may land before the cursor and be omitted, so
for a point-in-time-complete export re-enumerate after publishing
quiesces.

Artifacts that have been permanently deleted or removed by data
retention are not returned, and neither are Artifacts owned by a
since-deleted child organization. Artifacts listed in a chat message's
`artifacts` field are a separate resource and are not returned here;
download those with
`GET /v1/compliance/apps/artifacts/{artifact_version_id}/content`.

### Query parameters

- `limit: optional number`

  Maximum results (default: 20, max: 100)

  default: 20, minimum: 1, maximum: 100

- `"organization_ids[]": optional array of string`

  Filter by organization IDs (accepts `org_...` or organization UUID, up to 500). Enumerate IDs via `GET /v1/compliance/organizations`.

  maxItems: 500

- `page: optional string`

  Opaque pagination token from a previous response's `next_page` field. Pass this to retrieve the next page of results. Clients should treat this value as an opaque string and not attempt to parse or interpret its contents, as the format may change without notice.

- `updated_at: optional object`

  - `gt: optional string`

    Return only Artifacts updated after this time (RFC 3339 format). See `updated_at.gte` for the completeness caveat.

    format: date-time

  - `gte: optional string`

    Return only Artifacts updated at or after this time (RFC 3339 format). Time filters match an eventually-consistent index and Artifacts published before this field was recorded never match — omit the time filter for compliance-complete enumeration. For incremental export, apply a generous overlap margin between windows and dedupe by `id`: adjacent tiling silently misses items whose index update lagged their publish. Folder changes, such as sharing or unsharing a folder or moving an Artifact or folder, can change `read_mode` without changing `updated_at`, so time filters do not pick up those changes. To see an Artifact's current `read_mode`, omit the time filter.

    format: date-time

  - `lt: optional string`

    Return only Artifacts updated before this time (RFC 3339 format). Multiple time operators are AND-ed to the tightest bound. See `updated_at.gte` for the completeness caveat.

    format: date-time

  - `lte: optional string`

    Return only Artifacts updated at or before this time (RFC 3339 format). See `updated_at.gte` for the completeness caveat.

    format: date-time

- `"user_ids[]": optional array of string`

  Filter by owner user IDs (up to 200). Enumerate IDs via `GET /v1/compliance/organizations/{org_uuid}/users`.

  maxItems: 200

### Headers

- `"anthropic-version": string`

  The version of the Claude API to use. Send an available version on every request. A request that sends any other value, including an empty one, returns a 400 error. This endpoint treats a request that omits this header as version `2023-06-01`; some other Compliance API endpoints return a 400 error instead.

  See [API versions](https://platform.claude.com/docs/en/api/versioning?sdk=http) for the available versions.

- `"x-api-key": optional string`

### Returns

- `data: array of object`

  Page of Artifacts

  - `id: string`

    Artifact identifier (tagged ID)

  - `artifact_type: "claude_dashboards" or "claude_design" or "claude_design_systems" or 6 more`

    Which kind of Artifact this is: `code` for a page or site that was not made from an Artifact type, whichever Claude product it came from (for example Claude Code, chat or Cowork), or the built-in Artifact type it was made from — `claude_docs` (Claude Docs), `claude_slides` (Slides), `claude_design` (Design), `claude_design_systems` (a design system), `claude_motion` (Motion), `claude_dashboards` (Dashboards) or `claude_sheets` (Claude Sheets). `other` is an Artifact made from a built-in type this list does not name yet.

    - `"claude_dashboards"`

    - `"claude_design"`

    - `"claude_design_systems"`

    - `"claude_docs"`

    - `"claude_motion"`

    - `"claude_sheets"`

    - `"claude_slides"`

    - `"code"`

    - `"other"`

  - `name: string or null`

    The Artifact's current title, or null if none is recorded. Unlike `versions[].name`, it never falls back to a version identifier. It holds the title even when `versions` is empty, which is the case for a Claude Doc or a Claude Sheet. If nobody has named the Artifact, it can be a default title. It can differ from the title of the version that `published_version_id` names, and a Doc's title can differ from the first heading in its export.

  - `organization_uuid: string`

    Organization UUID this Artifact belongs to

  - `owner_user_id: string or null`

    Artifact owner's user identifier (tagged ID), or null for Artifacts published by an agent session rather than a user account. When set, it survives after the owner's account is deleted or the owner leaves every organization under the parent.

  - `published_version_id: string or null`

    Identifier of the version a non-owner viewer would render when `read_mode` permits them — the version the owner has pinned for non-owner readers if one is pinned, otherwise the owner's latest. When `read_mode` is `owner` no non-owner renders any version; the field still reports which version would be served were read_mode widened. Null for a Claude Doc or a Claude Sheet; see `versions`.

  - `read_mode: "org" or "owner" or "public" or "users"`

    Who can view this Artifact: only its owner, a named set of users, every member of its organization, or anyone on the internet (`public`)

    - `"org"`

    - `"owner"`

    - `"public"`

    - `"users"`

  - `updated_at: string or null`

    Artifact last update timestamp, or null for Artifacts published before this field was recorded

    format: date-time

  - `user: object or null`

    Artifact owner with email, or null if the Artifact was published by an agent session, the owner's account has been deleted, or the owner is no longer a member of an organization the key may read

    - `id: string`

      User identifier (tagged ID)

    - `email_address: string`

      User's email address

  - `versions: array of object`

    Up to roughly 20 most-recently-published versions of this Artifact (older versions are not retained). Metadata only — use `GET /v1/compliance/apps/code/artifacts/{artifact_id}/versions/{version_id}` to download a version's content. Empty for a Claude Doc or a Claude Sheet, because their versions hold only the web page that displays them, not the Doc's text or the Sheet's data. Download a Doc's text or a Sheet's data with `GET /v1/compliance/apps/code/artifacts/{artifact_id}/content?multi_file_format=zip`.

    - `id: string`

      Opaque version identifier

    - `created_at: string or null`

      When this version was published

      format: date-time

    - `name: string`

      Artifact title at this version. Falls back to the version identifier when the title for an older version is no longer retained.

- `has_more: boolean`

  Whether `next_page` is set. May be true for a page whose next page is empty — continue until `next_page` is absent.

- `next_page: string or null`

  Token to retrieve the next page. Use this as the 'page' parameter in your next request

### Example

```bash
curl https://api.anthropic.com/v1/compliance/apps/code/artifacts \
    -H 'anthropic-version: 2026-10-21' \
    -H "Authorization: Bearer $ANTHROPIC_COMPLIANCE_API_KEY"
```

#### Response (200)

```json
{
  "data": [
    {
      "id": "cart_01Tu9VwXyZaBcDeFgHiJkLmN",
      "artifact_type": "code",
      "name": "Team dashboard",
      "organization_uuid": "a1b2c3d4-e5f6-4789-a012-3456789abcde",
      "owner_user_id": "user_01WxYzAbCdEfGhJkMnPqRsTu",
      "published_version_id": "1741803761-9f3a",
      "read_mode": "org",
      "updated_at": "2025-03-14T09:05:17.456789Z",
      "user": {
        "id": "user_01WxYzAbCdEfGhJkMnPqRsTu",
        "email_address": "jane.doe@example.com"
      },
      "versions": [
        {
          "id": "1741803761-9f3a",
          "created_at": "2025-03-12T18:22:41.123456Z",
          "name": "Team dashboard"
        }
      ]
    }
  ],
  "has_more": true,
  "next_page": "cGFnZV90b2tlbl9leGFtcGxlXzE3MzQ1Njc4OTA="
}
```

## Download Code Artifact Version Content

**GET** `/v1/compliance/apps/code/artifacts/{artifact_id}/versions/{version_id}`

Streams the content of one version of an Artifact as the response body, in chunks with no `Content-Length`. With `multi_file_format=zip`, a version with more than one file, other than a Claude Doc's or a Claude Sheet's (an Artifact whose `artifact_type` is `claude_docs` or `claude_sheets`), comes back as a ZIP archive of its files.

Some Artifacts keep content outside their versions' files, such as data saved while people use them and files uploaded separately from a version. A download of a version does not include that content, and a ZIP archive's index, `files.json`, does not list it.

Headers: `Content-Type` (`application/zip` for a ZIP archive, otherwise the stored MIME type), `Content-Disposition: attachment; filename*=utf-8''<name>` (RFC 5987), `Cache-Control: no-store, private` and, when available, `Content-MD5` (base64). `<name>` is `{artifact_id}-{version_id}.zip` for a ZIP archive, otherwise `{artifact_id}-{version_id}.txt`, whatever the content is. `Content-MD5` is only on a single file stored uncompressed, so it is never on a ZIP archive. Check the body against it when present.

Errors specific to this download:

- `404`: the Artifact doesn't exist or the API key cannot read it, or the version is no longer kept. Older versions are dropped as new ones are published, so list the Artifact's versions again. You also get this when the organization's customer-managed encryption key can't be used. Retry once the key can be used again.
- `503`: the content can't be served right now, for example because its upload is still in progress or was abandoned. Retry with backoff.
- `422` with `error.details.error_code` `multi_file_unavailable`: the version cannot be returned as a single file, for example because it has more than one file. Add `multi_file_format=zip` when the error's message says to. A Claude Doc's or a Claude Sheet's version with more than one file gets this error with or without `multi_file_format=zip`, because it holds only the web page that displays the Doc or the Sheet. Download the Doc's text or the Sheet's data with `GET /v1/compliance/apps/code/artifacts/{artifact_id}/content?multi_file_format=zip`.
- `422` with `file_set_unavailable`: the request sets `multi_file_format=zip`, the version has more than one file, and one of them has a path the API cannot export. Do not retry.

An error after the download has started stops the body early, with the `200` status already sent. For example, this happens when a file stored compressed is too large once decompressed. A download that runs past a time limit stops the same way, so a large ZIP archive can end early, for example on a slow connection. For a single file with no `Content-MD5`, the only sign is a transfer that aborts before its last chunk, so treat a download that aborts this way as failed.

A ZIP archive of a version's files holds one top-level folder, named for the Artifact and version. That folder holds an index, `files.json`, and, under `files/`, the version's files that the archive includes. The index is written last, so treat an archive as incomplete if it cannot be opened or has no `files.json` in its top-level folder.

An archive can leave out some of the version's files, even all of them, and the response is still a `200`. Read `files` and `omitted_files` in the index to see which of them the archive holds and which it leaves out. An archive that holds no file has no `files/` folder. An Artifact can also keep content outside the version's files, and neither field shows when that is left out.

`files.json` includes these fields:

- `artifact_id`: the Artifact ID, as in the request.
- `version_id`: the version ID, as in the request.
- `title`: the title of the version in the archive, or that version's ID when no title is kept.
- `created_at`: when the version was published (RFC 3339, UTC), or null when that is not known.
- `files`: one entry for each file under `files/`, with `original_path` (the file's path in the version), `exported_as` (its path in the archive), `sha256` (lowercase hex), `size_bytes` (before compression) and `mime_type`. `exported_as` is the top-level folder, then `files/`, then `original_path`. A name that could not be saved or opened safely on every operating system is changed. Use `exported_as`, not `original_path`, to find a file in the archive.
- `omitted_files`: the version's files left out of the archive, each with `original_path`, `sha256`, `size_bytes` and `mime_type`. Some Artifacts are made from an Artifact type, which is itself an Artifact and holds files shared by everything made from it, such as the app that displays every Slides deck. Those shared files can be left out when an organization other than the Artifact's owns the type, as Anthropic does for its built-in types, or when the type has access rules the API does not recognize. Any other file the version points to in another Artifact can also be left out.

`files` and `omitted_files` together list at most 21,000 files, none over 32 MiB, and the `size_bytes` of the files in `files` add up to at most 1 GiB.

### Path parameters

- `artifact_id: string`

  The Artifact ID (tagged ID, e.g., cart_abc123)

- `version_id: string`

  Opaque version identifier from the Artifact's `versions` list

### Query parameters

- `multi_file_format: optional string`

  Set to `zip`, its only value, to ask for a ZIP archive with an index, `files.json`, when a version cannot be returned as a single file, such as when it has more than one file. Any other version can still come back as a single file, so check whether the file name in `Content-Disposition` ends in `.zip`. A Claude Doc's or a Claude Sheet's version never comes back as a ZIP.

### Headers

- `"anthropic-version": string`

  The version of the Claude API to use. Send an available version on every request. A request that sends any other value, including an empty one, returns a 400 error. This endpoint treats a request that omits this header as version `2023-06-01`; some other Compliance API endpoints return a 400 error instead.

  See [API versions](https://platform.claude.com/docs/en/api/versioning?sdk=http) for the available versions.

- `"x-api-key": optional string`

### Example

```bash
curl https://api.anthropic.com/v1/compliance/apps/code/artifacts/$ARTIFACT_ID/versions/$VERSION_ID \
    -H 'anthropic-version: 2026-10-21' \
    -H "Authorization: Bearer $ANTHROPIC_COMPLIANCE_API_KEY"
```

## Download Code Artifact Content

**GET** `/v1/compliance/apps/code/artifacts/{artifact_id}/content`

Streams an Artifact's current content as the response body, in chunks with no `Content-Length`.

For a Claude Doc (an Artifact whose `artifact_type` is `claude_docs`), the request must set `multi_file_format=zip`, and the content is the Doc's text as a ZIP archive of Word files. That ZIP has no `files.json`. It holds one Word file per text tab, in tab order, named `NN-<tab id>.docx`, where `NN` counts from `01`. A Doc with one text tab gets one file, `01-document.docx`.

For a Claude Sheet (an Artifact whose `artifact_type` is `claude_sheets`), the request must set `multi_file_format=zip` too, and the content is the Sheet's data as a ZIP archive that holds one .xlsx file, named `01-<id>.xlsx`, where `<id>` is an opaque identifier. The file has all of the Sheet's tabs and, when the Sheet has dropdowns, one more hidden tab that lists their options. It leaves out charts, conditional formatting and comments, among other things. A formula that an .xlsx file cannot hold is written as its result. If the Sheet's formulas cannot be calculated in time, every formula comes with `#VALUE!` in place of its result. That ZIP has no `files.json` either.

For any other Artifact, the download is of the latest version. With `multi_file_format=zip`, when the latest version has more than one file, it comes back as a ZIP archive of its files. Some Artifacts keep content outside their versions' files, such as data saved while people use them and files uploaded separately from a version. A single file does not include that content. A ZIP archive of a version's files includes it only if its index, `files.json`, lists it.

Headers: `Content-Type` (`application/zip` for a ZIP archive, otherwise the stored MIME type), `Content-Disposition: attachment; filename*=utf-8''<name>` (RFC 5987), `Cache-Control: no-store, private` and, when available, `Content-MD5` (base64). `<name>` is `{artifact_id}.zip` for a ZIP archive, otherwise `{artifact_id}.txt`, whatever the content is. `Content-MD5` is always on a Claude Doc's or a Claude Sheet's ZIP, only on a single file stored uncompressed, and never on a ZIP archive of a version's files. Check the body against it when present.

Errors specific to this download:

- `404`: the Artifact doesn't exist, or the API key cannot read it.
- `400` with `error.details.error_code` `cmek_key_disabled`: the organization's customer-managed encryption key can't be used, for example because it is disabled or revoked. Retry once the key can be used again.
- `503`: the content can't be produced right now. Wait the number of seconds in the `Retry-After` header, or retry with backoff when it is absent.
- `422` with `multi_file_unavailable`: the Artifact is a Claude Doc or a Claude Sheet and the request does not set `multi_file_format=zip`, or the latest version cannot be returned as a single file. Add the parameter when the error's message says to.
- `422` with `file_set_unavailable`: the request sets `multi_file_format=zip`, the Artifact is neither a Claude Doc nor a Claude Sheet, and one of the latest version's files has a path the API cannot export. Do not retry.
- `422` with `document_unavailable`: Claude Docs has no document it can export for the Doc, for example because it has no text tab or is in the trash. For a Claude Sheet, nothing can be returned as an .xlsx file, for example because the Sheet is in the trash. Retrying will not help unless that changes.
- `422` with `document_too_large`: the Doc's or the Sheet's export is over 16 MiB. Do not retry.
- `422` with `cmek_org_unsupported`: the organization uses customer-managed encryption keys and the export can't be served for it right now. Try again later, and contact Anthropic support if this continues.

An error after the download has started stops the body early, with the `200` status already sent. For example, this happens when a file stored compressed is too large once decompressed. A download that runs past a time limit stops the same way, so a large ZIP archive can end early, for example on a slow connection. For a single file with no `Content-MD5`, the only sign is a transfer that aborts before its last chunk, so treat a download that aborts this way as failed.

A ZIP archive of a version's files holds one top-level folder, named for the Artifact. That folder holds an index, `files.json`, and, under `files/`, the version's files that the archive includes. The index is written last, so treat an archive as incomplete if it cannot be opened or has no `files.json` in its top-level folder.

An archive can leave out some of the version's files, even all of them, and the response is still a `200`. Read `files` and `omitted_files` in the index to see which of them the archive holds and which it leaves out. An archive that holds no file has no `files/` folder. An Artifact can also keep content outside the version's files, and neither field shows when that is left out.

`files.json` includes these fields:

- `artifact_id`: the Artifact ID, as in the request.
- `version_id`: null.
- `title`: the title of the version in the archive, or that version's ID when no title is kept.
- `created_at`: when the version was published (RFC 3339, UTC), or null when that is not known.
- `files`: one entry for each file under `files/`, with `original_path` (the file's path in the version), `exported_as` (its path in the archive), `sha256` (lowercase hex), `size_bytes` (before compression) and `mime_type`. `exported_as` is the top-level folder, then `files/`, then `original_path`. A name that could not be saved or opened safely on every operating system is changed. Use `exported_as`, not `original_path`, to find a file in the archive.
- `omitted_files`: the version's files left out of the archive, each with `original_path`, `sha256`, `size_bytes` and `mime_type`. Some Artifacts are made from an Artifact type, which is itself an Artifact and holds files shared by everything made from it, such as the app that displays every Slides deck. Those shared files can be left out when an organization other than the Artifact's owns the type, as Anthropic does for its built-in types, or when the type has access rules the API does not recognize. Any other file the version points to in another Artifact can also be left out.

`files` and `omitted_files` together list at most 21,000 files, none over 32 MiB, and the `size_bytes` of the files in `files` add up to at most 1 GiB.

For a Claude Data dashboard (`claude_dashboards`) or a Claude Motion film (`claude_motion`), the ZIP archive also has the Artifact's content. For a dashboard, that is its page, its queries, the rows that editors saved and saved query results. For a film, that is its code, its text, the changes that editors made and a list of its media files. The content is in `files/_data.jsonl`, with one JSON object per line, each with a `type`:

- A `record` line has `collection`, `key` and `data`.
- The `end` line comes last and has `whole`.

The file is cut short at 30 MiB, at about 10,000 records or after a time limit, and the response is still a `200`. A dashboard's saved query results are cut first, then its saved rows. A film's list of media files is cut first, then its code and editors' changes. If records may be missing, the file is named `files/_data.partial.jsonl` and `whole` is `false`. These limits can change.

The file has only the current content, which can change without a new version. It omits earlier versions, a dashboard's drafts and a film's other variants. It can hold material that a film doesn't show.

It also omits uploaded files, although a record can hold an uploaded file's address or a small image, font or sound. It omits each person's private content, other organizations' saved results and any collection that the app doesn't export. Records can identify people. Saved query results contain rows fetched with one member's access to a data source. The format of `collection`, `key` and `data` is app-specific and can change without notice. Ignore unknown types and fields.

### Path parameters

- `artifact_id: string`

  The Artifact ID (tagged ID, e.g., cart_abc123)

### Query parameters

- `multi_file_format: optional string`

  Set to `zip`, its only value. A Claude Doc downloads only this way, as a ZIP archive of Word files, one per text tab. So does a Claude Sheet, as a ZIP archive that holds one .xlsx file. For any other Artifact, when the latest version has more than one file, it comes back as a ZIP archive of its files with an index, `files.json`. Otherwise the latest version can still come back as a single file, so check whether the file name in `Content-Disposition` ends in `.zip`.

### Headers

- `"anthropic-version": string`

  The version of the Claude API to use. Send an available version on every request. A request that sends any other value, including an empty one, returns a 400 error. This endpoint treats a request that omits this header as version `2023-06-01`; some other Compliance API endpoints return a 400 error instead.

  See [API versions](https://platform.claude.com/docs/en/api/versioning?sdk=http) for the available versions.

- `"x-api-key": optional string`

### Example

```bash
curl https://api.anthropic.com/v1/compliance/apps/code/artifacts/$ARTIFACT_ID/content \
    -H 'anthropic-version: 2026-10-21' \
    -H "Authorization: Bearer $ANTHROPIC_COMPLIANCE_API_KEY"
```

## Delete Code Artifact

**DELETE** `/v1/compliance/apps/code/artifacts/{artifact_id}`

Permanently deletes a Code Artifact and all its versions. This is a
destructive operation that cannot be undone. A 200 response means the
deletion is initiated and the Artifact is claimed; content removal
completes asynchronously.

Returns 404 for Artifacts that don't exist or belong to another parent
organization. Returns 404 on a repeated delete of an already-deleted
Artifact. Returns 403 with error code `deletion_not_allowed` in place of the 404
when the server cannot delete in every organization that the key reaches.

### Path parameters

- `artifact_id: string`

  The Artifact ID (tagged ID, e.g., cart_abc123)

### Headers

- `"anthropic-version": string`

  The version of the Claude API to use. Send an available version on every request. A request that sends any other value, including an empty one, returns a 400 error. This endpoint treats a request that omits this header as version `2023-06-01`; some other Compliance API endpoints return a 400 error instead.

  See [API versions](https://platform.claude.com/docs/en/api/versioning?sdk=http) for the available versions.

- `"x-api-key": optional string`

### Returns

- `type: "code_artifact_deleted"`

  Constant string confirming deletion

  default: code_artifact_deleted

- `code_artifact_id: string`

  The ID of the Artifact that was deleted

- `id: string`

  **Deprecated**: Use `code_artifact_id` instead; `id` always has the same value.

  Use `code_artifact_id` instead; it has the same value.

### Example

```bash
curl https://api.anthropic.com/v1/compliance/apps/code/artifacts/$ARTIFACT_ID \
    -X DELETE \
    -H 'anthropic-version: 2026-10-21' \
    -H "Authorization: Bearer $ANTHROPIC_COMPLIANCE_API_KEY"
```

#### Response (200)

```json
{
  "code_artifact_id": "cart_xyz789",
  "id": "cart_xyz789",
  "type": "code_artifact_deleted"
}
```

## Domain types

### Artifact List Response

- `ArtifactListResponse object`

  An Artifact: a page or site from a Claude product such as Claude Code,
  chat or Cowork, or a document made from one of Anthropic's built-in
  Artifact types (Claude Docs, Slides, Design, …). `artifact_type` says
  which.

  - `id: string`

    Artifact identifier (tagged ID)

  - `artifact_type: "claude_dashboards" or "claude_design" or "claude_design_systems" or 6 more`

    Which kind of Artifact this is: `code` for a page or site that was not made from an Artifact type, whichever Claude product it came from (for example Claude Code, chat or Cowork), or the built-in Artifact type it was made from — `claude_docs` (Claude Docs), `claude_slides` (Slides), `claude_design` (Design), `claude_design_systems` (a design system), `claude_motion` (Motion), `claude_dashboards` (Dashboards) or `claude_sheets` (Claude Sheets). `other` is an Artifact made from a built-in type this list does not name yet.

    - `"claude_dashboards"`

    - `"claude_design"`

    - `"claude_design_systems"`

    - `"claude_docs"`

    - `"claude_motion"`

    - `"claude_sheets"`

    - `"claude_slides"`

    - `"code"`

    - `"other"`

  - `name: string or null`

    The Artifact's current title, or null if none is recorded. Unlike `versions[].name`, it never falls back to a version identifier. It holds the title even when `versions` is empty, which is the case for a Claude Doc or a Claude Sheet. If nobody has named the Artifact, it can be a default title. It can differ from the title of the version that `published_version_id` names, and a Doc's title can differ from the first heading in its export.

  - `organization_uuid: string`

    Organization UUID this Artifact belongs to

  - `owner_user_id: string or null`

    Artifact owner's user identifier (tagged ID), or null for Artifacts published by an agent session rather than a user account. When set, it survives after the owner's account is deleted or the owner leaves every organization under the parent.

  - `published_version_id: string or null`

    Identifier of the version a non-owner viewer would render when `read_mode` permits them — the version the owner has pinned for non-owner readers if one is pinned, otherwise the owner's latest. When `read_mode` is `owner` no non-owner renders any version; the field still reports which version would be served were read_mode widened. Null for a Claude Doc or a Claude Sheet; see `versions`.

  - `read_mode: "org" or "owner" or "public" or "users"`

    Who can view this Artifact: only its owner, a named set of users, every member of its organization, or anyone on the internet (`public`)

    - `"org"`

    - `"owner"`

    - `"public"`

    - `"users"`

  - `updated_at: string or null`

    Artifact last update timestamp, or null for Artifacts published before this field was recorded

    format: date-time

  - `user: object or null`

    Artifact owner with email, or null if the Artifact was published by an agent session, the owner's account has been deleted, or the owner is no longer a member of an organization the key may read

    - `id: string`

      User identifier (tagged ID)

    - `email_address: string`

      User's email address

  - `versions: array of object`

    Up to roughly 20 most-recently-published versions of this Artifact (older versions are not retained). Metadata only — use `GET /v1/compliance/apps/code/artifacts/{artifact_id}/versions/{version_id}` to download a version's content. Empty for a Claude Doc or a Claude Sheet, because their versions hold only the web page that displays them, not the Doc's text or the Sheet's data. Download a Doc's text or a Sheet's data with `GET /v1/compliance/apps/code/artifacts/{artifact_id}/content?multi_file_format=zip`.

    - `id: string`

      Opaque version identifier

    - `created_at: string or null`

      When this version was published

      format: date-time

    - `name: string`

      Artifact title at this version. Falls back to the version identifier when the title for an older version is no longer retained.

### Artifact Delete Response

- `ArtifactDeleteResponse object`

  Response for deleting a Code Artifact.

  - `type: "code_artifact_deleted"`

    Constant string confirming deletion

    default: code_artifact_deleted

  - `code_artifact_id: string`

    The ID of the Artifact that was deleted

  - `id: string`

    **Deprecated**: Use `code_artifact_id` instead; `id` always has the same value.

    Use `code_artifact_id` instead; it has the same value.