---
title: Attachments
url: https://platform.claude.com/docs/en/api/compliance/apps/projects/attachments
---

# Attachments

## List project attachments

**GET** `/v1/compliance/apps/projects/{project_id}/attachments`

List files and documents attached to a project.

List files and project documents attached to the project referenced by project_id.
This includes the IDs of attached files, and attached project documents.

The raw binary content of attached files can be downloaded using the
GET /v1/compliance/apps/chats/files/{claude_file_id}/content endpoint.

The text content of attached project documents can be fetched using the
GET /v1/compliance/apps/projects/documents/{claude_proj_doc_id} endpoint.

### Path parameters

- `project_id: string`

  The project ID, as the list endpoint returns it (e.g., claude_proj_abc123)

### Query parameters

- `limit: optional number`

  Maximum results (default: 20, max: 100)

  default: 20, minimum: 1, maximum: 100

- `page: optional string`

  Opaque pagination token from a previous response's `next_page` field. Pass this to retrieve the next page of results. Clients should treat this value as an opaque string and not attempt to parse or interpret its contents, as the format may change without notice.

### Headers

- `"anthropic-version": string`

  The version of the Claude API to use. Send an available version on every request. A request that sends any other value, including an empty one, returns a 400 error. This endpoint treats a request that omits this header as version `2023-06-01`; some other Compliance API endpoints return a 400 error instead.

  See [API versions](https://platform.claude.com/docs/en/api/versioning?sdk=http) for the available versions.

- `"x-api-key": optional string`

### Returns

- `data: array of ProjectFile or ProjectDoc`

  List of attachments sorted chronologically by created_at, tie break by id

  - `ProjectFile object`

    File attachment reference for compliance responses.

    - `type: "project_file"`

      Discriminator marking this as a binary file

      default: project_file

    - `id: string`

      File identifier (e.g., 'claude_file_abcd'). Opaque: in a project whose `is_coordinated` is true it starts with `claude_proj_file_`, and each save of the file gives it a new `id` and `created_at`, after which the old `id` is not found.

    - `created_at: string`

      Creation timestamp (RFC 3339 format)

      format: date-time

    - `filename: string`

      Display name of the file (e.g., 'document.pdf'). In a project whose `is_coordinated` is true, its path from the project's root.

    - `md5: string or null`

      Lowercase hex MD5 of the file's preferred downloadable variant, when recorded. Null otherwise. Use the per-file `/metadata` endpoint for the authoritative value.

    - `mime_type: string`

      MIME type of the file's preferred downloadable variant when one is recorded, else 'application/octet-stream'. Use the per-file `/metadata` endpoint for the authoritative value.

    - `size_bytes: number or null`

      Size in bytes of the file's preferred downloadable variant, when recorded. Null otherwise. Use the per-file `/metadata` endpoint for the authoritative value.

  - `ProjectDoc object`

    Project document attachment reference for compliance responses.

    - `type: "project_doc"`

      Discriminator marking this as a plain text document

      default: project_doc

    - `id: string`

      Project document identifier (e.g., 'claude_proj_doc_abcd')

    - `created_at: string`

      Creation timestamp (RFC 3339 format)

      format: date-time

    - `filename: string`

      Display name of the document (e.g., 'document.txt')

    - `mime_type: "text/plain"`

      MIME type of the project document, always set to plain text

      default: text/plain

    - `updated_at: string or null`

      Last-modified timestamp of the document. Reserved for future use — currently always null.

      format: date-time

- `has_more: boolean`

  Whether more records exist beyond the current result set

- `next_page: string or null`

  To get the next page, use the 'next_page' from the current response as the 'page' in your next request

### Example

```bash
curl https://api.anthropic.com/v1/compliance/apps/projects/$PROJECT_ID/attachments \
    -H 'anthropic-version: 2026-10-21' \
    -H "Authorization: Bearer $ANTHROPIC_COMPLIANCE_API_KEY"
```

#### Response (200)

```json
{
  "data": [
    {
      "id": "id",
      "created_at": "2019-12-27T18:11:19.117Z",
      "filename": "filename",
      "md5": "md5",
      "mime_type": "mime_type",
      "size_bytes": 0,
      "type": "project_file"
    }
  ],
  "has_more": true,
  "next_page": "next_page"
}
```

## Domain types

### Attachment List Response

- `AttachmentListResponse = ProjectFile or ProjectDoc`

  - `ProjectFile object`

    File attachment reference for compliance responses.

    - `type: "project_file"`

      Discriminator marking this as a binary file

      default: project_file

    - `id: string`

      File identifier (e.g., 'claude_file_abcd'). Opaque: in a project whose `is_coordinated` is true it starts with `claude_proj_file_`, and each save of the file gives it a new `id` and `created_at`, after which the old `id` is not found.

    - `created_at: string`

      Creation timestamp (RFC 3339 format)

      format: date-time

    - `filename: string`

      Display name of the file (e.g., 'document.pdf'). In a project whose `is_coordinated` is true, its path from the project's root.

    - `md5: string or null`

      Lowercase hex MD5 of the file's preferred downloadable variant, when recorded. Null otherwise. Use the per-file `/metadata` endpoint for the authoritative value.

    - `mime_type: string`

      MIME type of the file's preferred downloadable variant when one is recorded, else 'application/octet-stream'. Use the per-file `/metadata` endpoint for the authoritative value.

    - `size_bytes: number or null`

      Size in bytes of the file's preferred downloadable variant, when recorded. Null otherwise. Use the per-file `/metadata` endpoint for the authoritative value.

  - `ProjectDoc object`

    Project document attachment reference for compliance responses.

    - `type: "project_doc"`

      Discriminator marking this as a plain text document

      default: project_doc

    - `id: string`

      Project document identifier (e.g., 'claude_proj_doc_abcd')

    - `created_at: string`

      Creation timestamp (RFC 3339 format)

      format: date-time

    - `filename: string`

      Display name of the document (e.g., 'document.txt')

    - `mime_type: "text/plain"`

      MIME type of the project document, always set to plain text

      default: text/plain

    - `updated_at: string or null`

      Last-modified timestamp of the document. Reserved for future use — currently always null.

      format: date-time