---
title: Chats
url: https://platform.claude.com/docs/en/api/compliance/apps/chats
---

# Chats

## List chats

**GET** `/v1/compliance/apps/chats`

Lists chat metadata with filtering capabilities for targeted
compliance review. Results are sorted chronologically (time ascending)
by the `order_by` key, with ties broken by id.

Incremental polling with `order_by=updated_at` returns a chat again
after it receives a new message, is moved into or out of a project, or
is deleted in claude.ai. A chat is not guaranteed to be returned again
after other edits, such as a rename.

**Deprecation notice:** Combining `user_ids[]` with any `updated_at.*`
filter is deprecated and will be rejected with HTTP 400 after
2026-09-22. For incremental polling by update time, omit `user_ids[]`
and set `order_by=updated_at` with `after_id` cursor pagination —
this returns the same chats across the whole organization in a single
request stream. For per-user listing, use `created_at.*` filters (or
no time filter) with the default `order_by`. `user_ids[]` with
`order_by=updated_at` is already rejected.

### Query parameters

- `after_id: optional string`

  Pagination cursor for retrieving the next page of results. To paginate, pass the `last_id` value from the most recent response. Clients should treat this value as an opaque string and not attempt to parse or interpret its contents, as the format may change without notice.

- `before_id: optional string`

  Pagination cursor for retrieving the previous page of results. To paginate, pass the `first_id` value from the most recent response. Clients should treat this value as an opaque string and not attempt to parse or interpret its contents, as the format may change without notice.

- `created_at: optional object`

  - `gt: optional string`

    Filter chats created after this time (RFC 3339 format)

    format: date-time

  - `gte: optional string`

    Filter chats created at or after this time (RFC 3339 format)

    format: date-time

  - `lt: optional string`

    Filter chats created before this time (RFC 3339 format)

    format: date-time

  - `lte: optional string`

    Filter chats created at or before this time (RFC 3339 format)

    format: date-time

- `limit: optional number`

  Maximum results (default: 100, max: 1000)

  default: 100, minimum: 1, maximum: 1000

- `order_by: optional "created_at" or "updated_at"`

  Sort key for results. `created_at` (default) sorts by chat creation time. `updated_at` sorts by last update time and is only supported for org-wide queries (omit user_ids[]). For org-wide queries, any time filter must match the sort key: `created_at.*` filters require `order_by=created_at`, and `updated_at.*` filters require `order_by=updated_at`.

  default: created_at

  - `"created_at"`

  - `"updated_at"`

- `"organization_ids[]": optional array of string`

  Filter by organization IDs (accepts `org_...` or organization UUID). Enumerate IDs via `GET /v1/compliance/organizations`.

- `"project_ids[]": optional array of string`

  Filter by project IDs. Enumerate IDs via `GET /v1/compliance/apps/projects`. A project whose `is_coordinated` is true holds no chats, so its ID adds none. Requires user_ids[]; not supported for org-wide queries.

- `updated_at: optional object`

  - `gt: optional string`

    Filter chats updated after this time (RFC 3339 format). Combining updated_at filters with `user_ids[]` is deprecated and will be rejected after 2026-09-22; for updated_at-windowed polling, omit `user_ids[]` and use `order_by=updated_at` with `after_id` pagination.

    format: date-time

  - `gte: optional string`

    Filter chats updated at or after this time (RFC 3339 format). Combining updated_at filters with `user_ids[]` is deprecated and will be rejected after 2026-09-22; for updated_at-windowed polling, omit `user_ids[]` and use `order_by=updated_at` with `after_id` pagination.

    format: date-time

  - `lt: optional string`

    Filter chats updated before this time (RFC 3339 format). Combining updated_at filters with `user_ids[]` is deprecated and will be rejected after 2026-09-22; for updated_at-windowed polling, omit `user_ids[]` and use `order_by=updated_at` with `after_id` pagination.

    format: date-time

  - `lte: optional string`

    Filter chats updated at or before this time (RFC 3339 format). Combining updated_at filters with `user_ids[]` is deprecated and will be rejected after 2026-09-22; for updated_at-windowed polling, omit `user_ids[]` and use `order_by=updated_at` with `after_id` pagination.

    format: date-time

- `"user_ids[]": optional array of string`

  Filter to chats created by specific users (max 10 per request). Omit for an org-wide query. Enumerate IDs via `GET /v1/compliance/organizations/{org_uuid}/users`. Deprecated combination: passing `user_ids[]` together with any `updated_at.*` filter is deprecated and will be rejected after 2026-09-22. For `updated_at`-windowed polling, omit `user_ids[]` and use `order_by=updated_at` with `after_id` pagination.

  maxItems: 10

### Headers

- `"anthropic-version": string`

  The version of the Claude API to use. Send an available version on every request. A request that sends any other value, including an empty one, returns a 400 error. This endpoint treats a request that omits this header as version `2023-06-01`; some other Compliance API endpoints return a 400 error instead.

  See [API versions](https://platform.claude.com/docs/en/api/versioning?sdk=http) for the available versions.

- `"x-api-key": optional string`

### Returns

- `data: array of object`

  List of chat metadata sorted chronologically by the request's `order_by` key (default `created_at`), tie break by id. A page can hold fewer than `limit` chats, even none, while `has_more` is true.

  - `id: string`

    Chat ID

  - `created_at: string`

    Creation timestamp

    format: date-time

  - `deleted_at: string or null`

    Deletion timestamp if deleted

    format: date-time

  - `href: string`

    URL to view this chat in claude.ai

  - `model: string or null`

    Model selected for this chat (e.g. 'claude-opus-5'). May be null for legacy chats that never had a model recorded.

  - `name: string`

    Chat name. Empty when `deleted_at` is set.

  - `organization_uuid: string`

    Organization UUID this chat belongs to

  - `project_id: string or null`

    Project ID this chat belongs to

  - `tags: map[string]`

    The tags set on the chat itself, as each tag key's text mapped to its value's text. A project's tags aren't included. Empty when the chat has no tags, when `deleted_at` is set, while the chat is in a project, or when its tags aren't served, so empty doesn't always mean that the chat has none.

  - `updated_at: string`

    Last update timestamp. Updated when the chat receives a new message, is moved into or out of a project, or is deleted in claude.ai. Other edits, such as renaming the chat, are not guaranteed to change it.

    format: date-time

  - `user: object or null`

    The user who created the chat. Null when the API key is restricted to one organization and the creator is no longer a member of it.

    - `id: string`

      User identifier

    - `email_address: string`

      User's email address

  - `organization_id: string`

    **Deprecated**

    Organization ID this chat belongs to

- `first_id: string or null`

  Opaque pagination cursor for the start of the current result set. Pass as `before_id` on the next request to page backwards. Backward pagination is only supported for per-user queries (`user_ids[]` set); org-wide queries do not accept `before_id`. Clients should treat this value as an opaque string and not attempt to parse or interpret its contents, as the format may change without notice. Set whenever `has_more` is true, even on an empty page.

- `has_more: boolean`

  Whether more records may exist beyond the current result set

- `last_id: string or null`

  Opaque pagination cursor for the end of the current result set. Pass as `after_id` on the next request to page forwards. Clients should treat this value as an opaque string and not attempt to parse or interpret its contents, as the format may change without notice. Set whenever `has_more` is true, even on an empty page.

### Example

```bash
curl https://api.anthropic.com/v1/compliance/apps/chats \
    -H 'anthropic-version: 2026-10-21' \
    -H "Authorization: Bearer $ANTHROPIC_COMPLIANCE_API_KEY"
```

#### Response (200)

```json
{
  "data": [
    {
      "id": "claude_chat_abc123",
      "name": "Product Requirements Discussion",
      "created_at": "2025-06-07T08:09:10Z",
      "updated_at": "2025-06-07T09:10:11Z",
      "organization_id": "org_abc123",
      "organization_uuid": "abcdef01-2345-6789-abcd-ef0123456789",
      "project_id": "claude_proj_xyz789",
      "model": "claude-opus-5",
      "user": {
        "id": "user_xyz456",
        "email_address": "user@example.com"
      },
      "tags": {},
      "href": "https://claude.ai/chat/abcdef01-2345-6789-abcd-ef0123456789"
    }
  ],
  "has_more": false,
  "first_id": "eyJrIjogImNyZWF0ZWRfYXQiLCAidCI6ICIyMDI1LTA2LTA3VDA4OjA5OjEwKzAwOjAwIiwgImlkIjogImFiY2RlZjAxLTIzNDUtNjc4OS1hYmNkLWVmMDEyMzQ1Njc4OSJ9",
  "last_id": "eyJrIjogImNyZWF0ZWRfYXQiLCAidCI6ICIyMDI1LTA2LTA3VDA4OjA5OjEwKzAwOjAwIiwgImlkIjogImFiY2RlZjAxLTIzNDUtNjc4OS1hYmNkLWVmMDEyMzQ1Njc4OSJ9"
}
```

## Delete chat

**DELETE** `/v1/compliance/apps/chats/{claude_chat_id}`

Permanently deletes a chat and all associated messages and
files. This is a destructive operation that cannot be undone.

A chat's remote sessions are deleted first. If that deletion cannot be
confirmed, the request returns a 503 with error code
`chat_delete_remote_sessions_unconfirmed` and leaves the chat unchanged.
You can retry the request.

### Path parameters

- `claude_chat_id: string`

  The chat ID (tagged ID, e.g., claude_chat_abc123)

### Headers

- `"anthropic-version": string`

  The version of the Claude API to use. Send an available version on every request. A request that sends any other value, including an empty one, returns a 400 error. This endpoint treats a request that omits this header as version `2023-06-01`; some other Compliance API endpoints return a 400 error instead.

  See [API versions](https://platform.claude.com/docs/en/api/versioning?sdk=http) for the available versions.

- `"x-api-key": optional string`

### Returns

- `type: optional "claude_chat_deleted"`

  Constant string confirming deletion

  default: claude_chat_deleted

- `claude_chat_id: string`

  The ID of the Claude chat that was deleted

- `id: string`

  **Deprecated**: Use `claude_chat_id` instead; `id` always has the same value.

  Use `claude_chat_id` instead; it has the same value.

### Example

```bash
curl https://api.anthropic.com/v1/compliance/apps/chats/$CLAUDE_CHAT_ID \
    -X DELETE \
    -H 'anthropic-version: 2026-10-21' \
    -H "Authorization: Bearer $ANTHROPIC_COMPLIANCE_API_KEY"
```

#### Response (200)

```json
{
  "claude_chat_id": "claude_chat_abc123",
  "id": "claude_chat_abc123",
  "type": "claude_chat_deleted"
}
```

## Domain types

### Chat List Response

- `ChatListResponse object`

  Chat metadata for listing chats (without messages).

  - `id: string`

    Chat ID

  - `created_at: string`

    Creation timestamp

    format: date-time

  - `deleted_at: string or null`

    Deletion timestamp if deleted

    format: date-time

  - `href: string`

    URL to view this chat in claude.ai

  - `model: string or null`

    Model selected for this chat (e.g. 'claude-opus-5'). May be null for legacy chats that never had a model recorded.

  - `name: string`

    Chat name. Empty when `deleted_at` is set.

  - `organization_uuid: string`

    Organization UUID this chat belongs to

  - `project_id: string or null`

    Project ID this chat belongs to

  - `tags: map[string]`

    The tags set on the chat itself, as each tag key's text mapped to its value's text. A project's tags aren't included. Empty when the chat has no tags, when `deleted_at` is set, while the chat is in a project, or when its tags aren't served, so empty doesn't always mean that the chat has none.

  - `updated_at: string`

    Last update timestamp. Updated when the chat receives a new message, is moved into or out of a project, or is deleted in claude.ai. Other edits, such as renaming the chat, are not guaranteed to change it.

    format: date-time

  - `user: object or null`

    The user who created the chat. Null when the API key is restricted to one organization and the creator is no longer a member of it.

    - `id: string`

      User identifier

    - `email_address: string`

      User's email address

  - `organization_id: string`

    **Deprecated**

    Organization ID this chat belongs to

### Chat Delete Response

- `ChatDeleteResponse object`

  Response for deleting a Claude chat.

  - `type: optional "claude_chat_deleted"`

    Constant string confirming deletion

    default: claude_chat_deleted

  - `claude_chat_id: string`

    The ID of the Claude chat that was deleted

  - `id: string`

    **Deprecated**: Use `claude_chat_id` instead; `id` always has the same value.

    Use `claude_chat_id` instead; it has the same value.

## Chats › Messages

### Get chat messages

**GET** `/v1/compliance/apps/chats/{claude_chat_id}/messages`

Retrieves message history and file metadata for a specific chat.

#### Path parameters

- `claude_chat_id: string`

  The chat ID (tagged ID, e.g., claude_chat_abc123)

#### Query parameters

- `after_id: optional string`

  Pagination cursor for retrieving the next page of results. To paginate, pass the `last_id` value from the most recent response. Clients should treat this value as an opaque string and not attempt to parse or interpret its contents, as the format may change without notice.

- `before_id: optional string`

  Pagination cursor for retrieving the previous page of results. To paginate, pass the `first_id` value from the most recent response. Clients should treat this value as an opaque string and not attempt to parse or interpret its contents, as the format may change without notice.

- `created_at: optional object`

  - `gt: optional string`

    Filter messages created after this time (RFC 3339 format)

    format: date-time

  - `gte: optional string`

    Filter messages created at or after this time (RFC 3339 format)

    format: date-time

  - `lt: optional string`

    Filter messages created before this time (RFC 3339 format)

    format: date-time

  - `lte: optional string`

    Filter messages created at or before this time (RFC 3339 format)

    format: date-time

- `limit: optional number`

  Maximum results (max: 1000). When omitted, the full result set is returned in one response.

  minimum: 1, maximum: 1000

- `order: optional "asc" or "desc"`

  Sort direction for messages within the response. `asc` (the default) returns oldest-first; `desc` returns newest-first.

  default: asc

  - `"asc"`

  - `"desc"`

- `tool_result_max_chars: optional number`

  Maximum characters returned per tool-result text item. Items longer than this are shortened and the block's `truncated` field is set. Pass -1 to disable the limit.

  default: 10000, minimum: -1

- `tool_use_input_max_chars: optional number`

  Maximum characters of JSON-encoded tool input returned per tool_use block. Inputs longer than this are shortened and the block's `truncated` field is set. Pass -1 to disable the limit.

  default: 10000, minimum: -1

- `updated_at: optional object`

  - `gt: optional string`

    Filter messages updated after this time (RFC 3339 format)

    format: date-time

  - `gte: optional string`

    Filter messages updated at or after this time (RFC 3339 format)

    format: date-time

  - `lt: optional string`

    Filter messages updated before this time (RFC 3339 format)

    format: date-time

  - `lte: optional string`

    Filter messages updated at or before this time (RFC 3339 format)

    format: date-time

#### Headers

- `"anthropic-version": string`

  The version of the Claude API to use. Send an available version on every request. A request that sends any other value, including an empty one, returns a 400 error. This endpoint treats a request that omits this header as version `2023-06-01`; some other Compliance API endpoints return a 400 error instead.

  See [API versions](https://platform.claude.com/docs/en/api/versioning?sdk=http) for the available versions.

- `"x-api-key": optional string`

#### Returns

- `id: string`

  Chat ID

- `chat_messages: array of object`

  Array of chat messages in order of created_at

  - `id: string`

    Unique identifier for the message e.g. 'claude_chat_msg_abcd1234'

  - `artifacts: array of object or null`

    Versioned documents generated or updated by the assistant in this message. Download via `GET /v1/compliance/apps/artifacts/{artifact_version_id}/content`.

    - `id: string`

      Artifact ID e.g. 'claude_artifact_abc123'

    - `artifact_type: string or null`

      MIME-like artifact type e.g. 'application/vnd.ant.code'

    - `title: string or null`

      Artifact title

    - `version_id: string`

      Artifact version ID e.g. 'claude_artifact_version_abc123'

  - `content: array of Text or ToolUse or ToolResult`

    Content blocks within the message

    - `Text object`

      Text content block.

      - `type: "text"`

        default: text

      - `added_as_context: boolean`

        True when this text block was added to a human message as context for the assistant: the user did not type it in the message box. The wording of the app's own notes for the assistant is not exported: such a block has an empty `text`. Other added text is exported and can include content that the user or their app chose. False does not mean that the user typed the text. Always false on the last text block of a message, on assistant messages, and on messages sent before 2026-10-09, whose notes are exported in full.

        default: false

      - `text: string`

        Text content from human or assistant

      - `thinking_redacted: boolean`

        True when content enclosed in the assistant's internal-reasoning tags (or the tag markup itself) was removed from `text` during export. Removal never occurs with this field false. Always false on human messages.

        default: false

      - `truncated: boolean`

        True when `text` was shortened by the server's fixed per-string bound (1 MiB). Always false on chat text blocks.

        default: false

    - `ToolUse object`

      Tool invocation requested by the assistant.

      - `type: "tool_use"`

        default: tool_use

      - `id: string or null`

        Tool-use ID, e.g. 'toolu_01AbC...'

      - `input: string`

        Arguments passed to the tool, as a JSON-encoded string. May be shortened — see the `truncated` field

      - `integration_name: string or null`

        Name of the integration that provides this tool, when applicable

      - `mcp_server_url: string or null`

        Base URL (scheme, host, and path only) of the MCP server that provides this tool, when applicable

      - `name: string`

        Name of the tool invoked

      - `truncated: boolean`

        True when `input` was shortened. Pass the endpoint's tool-use input max parameter as -1 to request full content, subject to any server-side maximum the endpoint enforces.

        default: false

    - `ToolResult object`

      Result returned by a tool invocation.

      - `type: "tool_result"`

        default: tool_result

      - `content: array of object`

        Text content returned by the tool. Generated files are surfaced via the message's `generated_files` list; other non-text item types (including images and links) are omitted.

        - `type: "text"`

          default: text

        - `text: string`

          Text returned by the tool

      - `integration_name: string or null`

        Name of the integration that provides this tool, when applicable

      - `is_error: boolean`

        True when the tool reported an error

      - `mcp_server_url: string or null`

        Base URL (scheme, host, and path only) of the MCP server that provides this tool, when applicable

      - `name: string`

        Name of the tool that produced this result

      - `tool_use_id: string or null`

        ID of the tool_use block this result responds to

      - `truncated: boolean`

        True when one or more text items in `content` were shortened. Pass the endpoint's tool-result max parameter as -1 to request full content, subject to any server-side maximum the endpoint enforces.

        default: false

  - `created_at: string`

    Message creation timestamp - For human: when they sent the message, For assistant: when it completed the last content block

    format: date-time

  - `files: array of object or null`

    Binary file attachments uploaded by the user. Download via `GET /v1/compliance/apps/chats/files/{claude_file_id}/content`.

    - `id: string`

      File ID

    - `created_at: string`

      File creation timestamp

      format: date-time

    - `filename: string`

      Display name of the file

    - `md5: string or null`

      Lowercase hex MD5 of the file's preferred downloadable variant, as recorded at upload time. Null when no stored hash is available.

    - `mime_type: string or null`

      MIME type of the file's preferred downloadable variant (e.g. 'application/pdf')

    - `purview_sensitivity_labels: Found or NotApplicable or Unreadable or NotChecked or null`

      The Microsoft Purview sensitivity labels that the file had when it was uploaded. Null when no answer is available, for example because Anthropic had not enabled this field for the organization when the file was uploaded, and always for a project file. Only `found` with an empty `labels` means that the file had no label. `found` alone does not mean that the file had one, so a rule that looks for labeled files must test the entries of `labels` and not only `type`. Treat a `type` that you do not recognize as an answer that is not known. The values come from unsigned text inside the file, so they are a signal to alert on and not proof of how the file is classified.

      - `Found object`

        The file's labels were read. If `labels` is empty, every place where a file of this type can store a label was read, and the file has no label other than ones marked disabled or removed.

        - `type: optional "found"`

          default: found

        - `labels: optional array of object`

          The labels that the file applies, in no particular order: at most 16, and no two with the same `label_id` and `entra_tenant_id`. If there is at least one, others may exist, because part of the file could not be read, the file names more than 16, or an ID in it is not a GUID.

          - `label_id: string`

            ID of the label in Microsoft Purview, a lowercase GUID.

          - `entra_tenant_id: optional string or null`

            Directory (tenant) ID of the Microsoft Entra tenant that the label belongs to, a lowercase GUID. Null or absent when the file does not name exactly one tenant for the label, or names something that is not a GUID.

          - `has_protection: optional boolean or null`

            Whether the file says that the label encrypts it. Null or absent when the file does not say.

          - `label_name: optional string or null`

            The name that the file gives the label, at most 256 characters. Returned only in file metadata and on the files of chat messages, not in the Activity Feed. It can differ from the label's display name in Microsoft Purview, so use `label_id` to look that up. Null or absent when no name was recorded, for example because the file stores no usable name or was uploaded before Anthropic began recording names.

          - `set_at: optional string or null`

            When the file says the label was applied, in UTC and whole seconds. Null or absent when it gives no time that can be read.

            format: date-time

      - `NotApplicable object`

        Labels are not read from files of this type, whether or not such a file could hold one.

        - `type: optional "not_applicable"`

          default: not_applicable

      - `Unreadable object`

        No label could be read because of the file itself, for example because it is damaged or in an older Office format such as .doc.

        - `type: optional "unreadable"`

          default: unreadable

      - `NotChecked object`

        The read was not made or not completed for a reason that has nothing to do with the file's content, such as a timeout.

        - `type: optional "not_checked"`

          default: not_checked

    - `size_bytes: number or null`

      Size in bytes of the file's preferred downloadable variant, if known. Null for older files uploaded before size was recorded.

  - `generated_files: array of object or null`

    Downloadable files the assistant created via tool use (e.g. PDF, spreadsheet, slide deck). Distinct from `files`, which are uploads attached to the message. Download via `GET /v1/compliance/apps/chats/generated-files/{claude_gen_file_id}/content`.

    - `id: string`

      Generated-file id, e.g. 'claude_gen_file_abc123'. Treat the whole id as an opaque string; the encoding may change without notice.

    - `filename: string`

      Display name of the generated file

    - `md5: string or null`

      Lowercase hex MD5 of the generated file, when available. Null when no stored hash is available.

    - `mime_type: string or null`

      MIME type of the file, when known

    - `size_bytes: number or null`

      Size in bytes of the generated file, when available. Null when the file has expired or size is not recorded.

  - `role: "assistant" or "user"`

    Message sender (user or assistant)

    - `"assistant"`

    - `"user"`

- `created_at: string`

  Creation timestamp

  format: date-time

- `deleted_at: string or null`

  Deletion timestamp if deleted

  format: date-time

- `first_id: string or null`

  Opaque pagination cursor for the first message in the current result set. Pass as `before_id` on the next request to page backwards. Clients should treat this value as an opaque string and not attempt to parse or interpret its contents, as the format may change without notice.

- `has_more: boolean`

  Whether more chat messages exist beyond the current result set. Use `last_id` as `after_id` in a follow-up request to page forward.

  default: false

- `href: string`

  URL to view this chat in claude.ai

- `last_id: string or null`

  Opaque pagination cursor for the last message in the current result set. Pass as `after_id` on the next request to page forwards. Clients should treat this value as an opaque string and not attempt to parse or interpret its contents, as the format may change without notice.

- `model: string or null`

  Model selected for this chat (e.g. 'claude-opus-5'). May be null for legacy chats that never had a model recorded.

- `name: string`

  Chat name. Empty when `deleted_at` is set.

- `organization_uuid: string`

  Organization UUID this chat belongs to

- `project_id: string or null`

  Project ID this chat belongs to

- `tags: map[string]`

  The tags set on the chat itself, as each tag key's text mapped to its value's text. A project's tags aren't included. Empty when the chat has no tags, when `deleted_at` is set, while the chat is in a project, or when its tags aren't served, so empty doesn't always mean that the chat has none.

- `updated_at: string`

  Last update timestamp. Updated when the chat receives a new message, is moved into or out of a project, or is deleted in claude.ai. Other edits, such as renaming the chat, are not guaranteed to change it.

  format: date-time

- `user: object or null`

  The user who created the chat. Null when the API key is restricted to one organization and the creator is no longer a member of it.

  - `id: string`

    User identifier

  - `email_address: string`

    User's email address

- `organization_id: string`

  **Deprecated**

  Organization ID this chat belongs to

#### Example

```bash
curl https://api.anthropic.com/v1/compliance/apps/chats/$CLAUDE_CHAT_ID/messages \
    -H 'anthropic-version: 2026-10-21' \
    -H "Authorization: Bearer $ANTHROPIC_COMPLIANCE_API_KEY"
```

##### Response (200)

```json
{
  "id": "claude_chat_abc123",
  "name": "Product Requirements Discussion",
  "created_at": "2025-06-07T08:09:10Z",
  "updated_at": "2025-06-07T08:10:05Z",
  "organization_id": "org_abc123",
  "organization_uuid": "abcdef01-2345-6789-abcd-ef0123456789",
  "project_id": "claude_proj_xyz789",
  "model": "claude-opus-5",
  "user": {
    "id": "user_xyz456",
    "email_address": "user@example.com"
  },
  "tags": {},
  "href": "https://claude.ai/chat/abcdef01-2345-6789-abcd-ef0123456789",
  "chat_messages": [
    {
      "id": "claude_chat_msg_abc123",
      "role": "user",
      "created_at": "2025-06-07T08:09:10Z",
      "content": [
        {
          "type": "text",
          "text": "Can you help me draft requirements for our new dashboard feature?",
          "truncated": false,
          "thinking_redacted": false,
          "added_as_context": false
        }
      ],
      "files": [
        {
          "id": "claude_file_xyz789",
          "filename": "dashboard_mockup_v1.pdf",
          "mime_type": "application/pdf",
          "size_bytes": 12345,
          "md5": "5d41402abc4b2a76b9719d911017c592",
          "created_at": "2025-06-07T08:09:10Z"
        }
      ]
    },
    {
      "id": "claude_chat_msg_def456",
      "role": "assistant",
      "created_at": "2025-06-07T08:09:11Z",
      "content": [
        {
          "type": "text",
          "text": "I'd be happy to help you draft requirements for your dashboard feature...",
          "truncated": false,
          "thinking_redacted": false,
          "added_as_context": false
        }
      ],
      "artifacts": [
        {
          "id": "claude_artifact_abc123",
          "version_id": "claude_artifact_version_xyz789",
          "title": "Dashboard Requirements Draft",
          "artifact_type": "text/markdown"
        }
      ]
    },
    {
      "id": "claude_chat_msg_ghi789",
      "role": "user",
      "created_at": "2025-06-07T08:10:00Z",
      "content": [
        {
          "type": "text",
          "text": "Are there any open support tickets about the dashboard?",
          "truncated": false,
          "thinking_redacted": false,
          "added_as_context": false
        }
      ]
    },
    {
      "id": "claude_chat_msg_jkl012",
      "role": "assistant",
      "created_at": "2025-06-07T08:10:05Z",
      "content": [
        {
          "type": "tool_use",
          "id": "toolu_01Abc",
          "name": "search_tickets",
          "input": "{\"query\":\"dashboard\",\"status\":\"open\"}",
          "truncated": false,
          "integration_name": "Example Integration",
          "mcp_server_url": "https://mcp.example.com"
        },
        {
          "type": "tool_result",
          "tool_use_id": "toolu_01Abc",
          "name": "search_tickets",
          "is_error": false,
          "integration_name": "Example Integration",
          "mcp_server_url": "https://mcp.example.com",
          "content": [
            {
              "type": "text",
              "text": "2 open tickets: #1042 Dashboard loads slowly; #1057 Export button missing"
            }
          ],
          "truncated": false
        },
        {
          "type": "text",
          "text": "There are two open tickets: one about slow loading and one about a missing export button.",
          "truncated": false,
          "thinking_redacted": false,
          "added_as_context": false
        }
      ]
    }
  ],
  "has_more": false,
  "first_id": "eyJtc2dfdXVpZCI6ICIwZjcwYjA2Ni0uLi4ifQ==",
  "last_id": "eyJtc2dfdXVpZCI6ICI3YzFlOWQ0Yi0uLi4ifQ=="
}
```

## Chats › Files

### Get file metadata

**GET** `/v1/compliance/apps/chats/files/{claude_file_id}`

Retrieves metadata for a file referenced in chat messages, without
downloading the file content. Use the sibling `/content` endpoint to
download the bytes.

#### Path parameters

- `claude_file_id: string`

  The file ID (tagged ID, e.g., claude_file_abc123). Also use this endpoint for the id of any `project_file` that a project's attachments endpoint returns.

#### Headers

- `"anthropic-version": string`

  The version of the Claude API to use. Send an available version on every request. A request that sends any other value, including an empty one, returns a 400 error. This endpoint treats a request that omits this header as version `2023-06-01`; some other Compliance API endpoints return a 400 error instead.

  See [API versions](https://platform.claude.com/docs/en/api/versioning?sdk=http) for the available versions.

- `"x-api-key": optional string`

#### Returns

- `id: string`

  File ID

- `claude_chat_ids: array of string`

  Chats this file is attached to. A file can be referenced by messages across multiple chats.

- `created_at: string`

  File creation timestamp

  format: date-time

- `filename: string or null`

  Display name of the file, if set

- `md5: string or null`

  Lowercase hex MD5 of the file's preferred downloadable variant, as recorded at upload time. Null when no stored hash is available. The sibling `/content` endpoint also sets a `Content-MD5` header (base64 per RFC 1864) computed over the exact served bytes; when the two disagree, the header is authoritative.

- `message_ids: array of string`

  Chat message IDs this file is attached to. A file can be referenced by multiple messages.

- `mime_type: string or null`

  MIME type of the file's preferred downloadable variant (e.g. 'application/pdf'). May be null for files with no downloadable content (e.g. code-interpreter outputs).

- `purview_sensitivity_labels: Found or NotApplicable or Unreadable or NotChecked or null`

  The Microsoft Purview sensitivity labels that the file had when it was uploaded. Null when no answer is available, for example because Anthropic had not enabled this field for the organization when the file was uploaded, and always for a project file. Only `found` with an empty `labels` means that the file had no label. `found` alone does not mean that the file had one, so a rule that looks for labeled files must test the entries of `labels` and not only `type`. Treat a `type` that you do not recognize as an answer that is not known. The values come from unsigned text inside the file, so they are a signal to alert on and not proof of how the file is classified.

  - `Found object`

    The file's labels were read. If `labels` is empty, every place where a file of this type can store a label was read, and the file has no label other than ones marked disabled or removed.

    - `type: optional "found"`

      default: found

    - `labels: optional array of object`

      The labels that the file applies, in no particular order: at most 16, and no two with the same `label_id` and `entra_tenant_id`. If there is at least one, others may exist, because part of the file could not be read, the file names more than 16, or an ID in it is not a GUID.

      - `label_id: string`

        ID of the label in Microsoft Purview, a lowercase GUID.

      - `entra_tenant_id: optional string or null`

        Directory (tenant) ID of the Microsoft Entra tenant that the label belongs to, a lowercase GUID. Null or absent when the file does not name exactly one tenant for the label, or names something that is not a GUID.

      - `has_protection: optional boolean or null`

        Whether the file says that the label encrypts it. Null or absent when the file does not say.

      - `label_name: optional string or null`

        The name that the file gives the label, at most 256 characters. Returned only in file metadata and on the files of chat messages, not in the Activity Feed. It can differ from the label's display name in Microsoft Purview, so use `label_id` to look that up. Null or absent when no name was recorded, for example because the file stores no usable name or was uploaded before Anthropic began recording names.

      - `set_at: optional string or null`

        When the file says the label was applied, in UTC and whole seconds. Null or absent when it gives no time that can be read.

        format: date-time

  - `NotApplicable object`

    Labels are not read from files of this type, whether or not such a file could hold one.

    - `type: optional "not_applicable"`

      default: not_applicable

  - `Unreadable object`

    No label could be read because of the file itself, for example because it is damaged or in an older Office format such as .doc.

    - `type: optional "unreadable"`

      default: unreadable

  - `NotChecked object`

    The read was not made or not completed for a reason that has nothing to do with the file's content, such as a timeout.

    - `type: optional "not_checked"`

      default: not_checked

- `size_bytes: number or null`

  Size in bytes of the file's preferred downloadable variant, if known

#### Example

```bash
curl https://api.anthropic.com/v1/compliance/apps/chats/files/$CLAUDE_FILE_ID \
    -H 'anthropic-version: 2026-10-21' \
    -H "Authorization: Bearer $ANTHROPIC_COMPLIANCE_API_KEY"
```

##### Response (200)

```json
{
  "id": "claude_file_xyz789",
  "filename": "quarterly_report.pdf",
  "mime_type": "application/pdf",
  "size_bytes": 1048576,
  "md5": "5d41402abc4b2a76b9719d911017c592",
  "created_at": "2024-01-15T10:30:00Z",
  "message_ids": [
    "claude_chat_msg_abc123"
  ],
  "claude_chat_ids": [
    "claude_chat_def456"
  ]
}
```

### Delete file

**DELETE** `/v1/compliance/apps/chats/files/{claude_file_id}`

Permanently deletes a specific file. This is a destructive
operation that cannot be undone.

#### Path parameters

- `claude_file_id: string`

  The file ID (tagged ID, e.g., claude_file_abc123)

#### Headers

- `"anthropic-version": string`

  The version of the Claude API to use. Send an available version on every request. A request that sends any other value, including an empty one, returns a 400 error. This endpoint treats a request that omits this header as version `2023-06-01`; some other Compliance API endpoints return a 400 error instead.

  See [API versions](https://platform.claude.com/docs/en/api/versioning?sdk=http) for the available versions.

- `"x-api-key": optional string`

#### Returns

- `type: optional "claude_file_deleted"`

  Constant string confirming deletion

  default: claude_file_deleted

- `claude_file_id: string`

  The ID of the file that was deleted

- `id: string`

  **Deprecated**: Use `claude_file_id` instead; `id` always has the same value.

  Use `claude_file_id` instead; it has the same value.

#### Example

```bash
curl https://api.anthropic.com/v1/compliance/apps/chats/files/$CLAUDE_FILE_ID \
    -X DELETE \
    -H 'anthropic-version: 2026-10-21' \
    -H "Authorization: Bearer $ANTHROPIC_COMPLIANCE_API_KEY"
```

##### Response (200)

```json
{
  "claude_file_id": "claude_file_xyz789",
  "id": "claude_file_xyz789",
  "type": "claude_file_deleted"
}
```

### Download file content

**GET** `/v1/compliance/apps/chats/files/{claude_file_id}/content`

Downloads the binary content of a file referenced in chat messages.

An image file created on or after December 15, 2026 (UTC) downloads as the original
file, in its own format, with any embedded metadata such as location or Content
Credentials. An older image file, or one whose original is unavailable, usually
downloads as a JPEG copy, which may be resized and has no such metadata.

#### Path parameters

- `claude_file_id: string`

  The file ID (tagged ID, e.g., claude_file_abc123). Also use this endpoint for the id of any `project_file` that a project's attachments endpoint returns.

#### Headers

- `"anthropic-version": string`

  The version of the Claude API to use. Send an available version on every request. A request that sends any other value, including an empty one, returns a 400 error. This endpoint treats a request that omits this header as version `2023-06-01`; some other Compliance API endpoints return a 400 error instead.

  See [API versions](https://platform.claude.com/docs/en/api/versioning?sdk=http) for the available versions.

- `"x-api-key": optional string`

#### Example

```bash
curl https://api.anthropic.com/v1/compliance/apps/chats/files/$CLAUDE_FILE_ID/content \
    -H 'anthropic-version: 2026-10-21' \
    -H "Authorization: Bearer $ANTHROPIC_COMPLIANCE_API_KEY"
```

## Chats › Generated Files

### Get Claude-generated file metadata

**GET** `/v1/compliance/apps/chats/generated-files/{claude_gen_file_id}`

Returns metadata for a file the assistant created via tool use.

Use the sibling `/content` endpoint to download the bytes.

#### Path parameters

- `claude_gen_file_id: string`

  The generated-file id (e.g., 'claude_gen_file_abc123') as returned in `chat_messages[].generated_files[].id` from `GET /v1/compliance/apps/chats/{claude_chat_id}/messages`. Treat it as an opaque string; every id listed there is accepted.

#### Headers

- `"anthropic-version": string`

  The version of the Claude API to use. Send an available version on every request. A request that sends any other value, including an empty one, returns a 400 error. This endpoint treats a request that omits this header as version `2023-06-01`; some other Compliance API endpoints return a 400 error instead.

  See [API versions](https://platform.claude.com/docs/en/api/versioning?sdk=http) for the available versions.

- `"x-api-key": optional string`

#### Returns

- `id: string`

  Opaque generated-file id, e.g. 'claude_gen_file_abc123'.

- `claude_chat_id: string or null`

  The chat this generated file belongs to. When several chats use the file, one of them. Null when no chat is recorded for the file.

- `created_at: string or null`

  File creation timestamp, when available

  format: date-time

- `filename: string`

  Display name of the generated file

- `md5: string or null`

  Lowercase hex MD5 of the stored file. Null when no stored hash is available. The sibling `/content` endpoint also sets a `Content-MD5` header (base64 per RFC 1864) computed over the exact served bytes.

- `mime_type: string or null`

  MIME type of the stored file, when available

- `size_bytes: number or null`

  Size in bytes of the stored file, when available

#### Example

```bash
curl https://api.anthropic.com/v1/compliance/apps/chats/generated-files/$CLAUDE_GEN_FILE_ID \
    -H 'anthropic-version: 2026-10-21' \
    -H "Authorization: Bearer $ANTHROPIC_COMPLIANCE_API_KEY"
```

##### Response (200)

```json
{
  "id": "id",
  "claude_chat_id": "claude_chat_id",
  "created_at": "2019-12-27T18:11:19.117Z",
  "filename": "filename",
  "md5": "md5",
  "mime_type": "mime_type",
  "size_bytes": 0
}
```

### Download a Claude-generated file

**GET** `/v1/compliance/apps/chats/generated-files/{claude_gen_file_id}/content`

Downloads the binary content of a file the assistant created via tool use.

#### Path parameters

- `claude_gen_file_id: string`

  The generated-file id (e.g., 'claude_gen_file_abc123') as returned in `chat_messages[].generated_files[].id` from `GET /v1/compliance/apps/chats/{claude_chat_id}/messages`. Treat it as an opaque string; every id listed there is accepted.

#### Headers

- `"anthropic-version": string`

  The version of the Claude API to use. Send an available version on every request. A request that sends any other value, including an empty one, returns a 400 error. This endpoint treats a request that omits this header as version `2023-06-01`; some other Compliance API endpoints return a 400 error instead.

  See [API versions](https://platform.claude.com/docs/en/api/versioning?sdk=http) for the available versions.

- `"x-api-key": optional string`

#### Example

```bash
curl https://api.anthropic.com/v1/compliance/apps/chats/generated-files/$CLAUDE_GEN_FILE_ID/content \
    -H 'anthropic-version: 2026-10-21' \
    -H "Authorization: Bearer $ANTHROPIC_COMPLIANCE_API_KEY"
```