---
title: Code
url: https://platform.claude.com/docs/en/api/compliance/apps/code
---

# Code

## Code › Artifacts

### List Code Artifacts

**GET** `/v1/compliance/apps/code/artifacts`

List Artifacts owned by organizations under the parent organization.

Results are sorted by Artifact identifier. Pages may be short or empty
while `next_page` is still set — continue until `next_page` is absent.
Artifacts are sorted by identifier (not creation time): an Artifact
published during an export may land before the cursor and be omitted, so
for a point-in-time-complete export re-enumerate after publishing
quiesces.

Artifacts that have been permanently deleted or removed by data
retention are not returned, and neither are Artifacts owned by a
since-deleted child organization. Artifacts listed in a chat message's
`artifacts` field are a separate resource and are not returned here;
download those with
`GET /v1/compliance/apps/artifacts/{artifact_version_id}/content`.

#### Query parameters

- `limit: optional number`

  Maximum results (default: 20, max: 100)

  default: 20, minimum: 1, maximum: 100

- `"organization_ids[]": optional array of string`

  Filter by organization IDs (accepts `org_...` or organization UUID, up to 500). Enumerate IDs via `GET /v1/compliance/organizations`.

  maxItems: 500

- `page: optional string`

  Opaque pagination token from a previous response's `next_page` field. Pass this to retrieve the next page of results. Clients should treat this value as an opaque string and not attempt to parse or interpret its contents, as the format may change without notice.

- `updated_at: optional object`

  - `gt: optional string`

    Return only Artifacts updated after this time (RFC 3339 format). See `updated_at.gte` for the completeness caveat.

    format: date-time

  - `gte: optional string`

    Return only Artifacts updated at or after this time (RFC 3339 format). Time filters match an eventually-consistent index and Artifacts published before this field was recorded never match — omit the time filter for compliance-complete enumeration. For incremental export, apply a generous overlap margin between windows and dedupe by `id`: adjacent tiling silently misses items whose index update lagged their publish. Folder changes, such as sharing or unsharing a folder or moving an Artifact or folder, can change `read_mode` without changing `updated_at`, so time filters do not pick up those changes. To see an Artifact's current `read_mode`, omit the time filter.

    format: date-time

  - `lt: optional string`

    Return only Artifacts updated before this time (RFC 3339 format). Multiple time operators are AND-ed to the tightest bound. See `updated_at.gte` for the completeness caveat.

    format: date-time

  - `lte: optional string`

    Return only Artifacts updated at or before this time (RFC 3339 format). See `updated_at.gte` for the completeness caveat.

    format: date-time

- `"user_ids[]": optional array of string`

  Filter by owner user IDs (up to 200). Enumerate IDs via `GET /v1/compliance/organizations/{org_uuid}/users`.

  maxItems: 200

#### Headers

- `"anthropic-version": string`

  The version of the Claude API to use. Send an available version on every request. A request that sends any other value, including an empty one, returns a 400 error. This endpoint treats a request that omits this header as version `2023-06-01`; some other Compliance API endpoints return a 400 error instead.

  See [API versions](https://platform.claude.com/docs/en/api/versioning?sdk=http) for the available versions.

- `"x-api-key": optional string`

#### Returns

- `data: array of object`

  Page of Artifacts

  - `id: string`

    Artifact identifier (tagged ID)

  - `artifact_type: "claude_dashboards" or "claude_design" or "claude_design_systems" or 6 more`

    Which kind of Artifact this is: `code` for a page or site that was not made from an Artifact type, whichever Claude product it came from (for example Claude Code, chat or Cowork), or the built-in Artifact type it was made from — `claude_docs` (Claude Docs), `claude_slides` (Slides), `claude_design` (Design), `claude_design_systems` (a design system), `claude_motion` (Motion), `claude_dashboards` (Dashboards) or `claude_sheets` (Claude Sheets). `other` is an Artifact made from a built-in type this list does not name yet.

    - `"claude_dashboards"`

    - `"claude_design"`

    - `"claude_design_systems"`

    - `"claude_docs"`

    - `"claude_motion"`

    - `"claude_sheets"`

    - `"claude_slides"`

    - `"code"`

    - `"other"`

  - `name: string or null`

    The Artifact's current title, or null if none is recorded. Unlike `versions[].name`, it never falls back to a version identifier. It holds the title even when `versions` is empty, which is the case for a Claude Doc or a Claude Sheet. If nobody has named the Artifact, it can be a default title. It can differ from the title of the version that `published_version_id` names, and a Doc's title can differ from the first heading in its export.

  - `organization_uuid: string`

    Organization UUID this Artifact belongs to

  - `owner_user_id: string or null`

    Artifact owner's user identifier (tagged ID), or null for Artifacts published by an agent session rather than a user account. When set, it survives after the owner's account is deleted or the owner leaves every organization under the parent.

  - `published_version_id: string or null`

    Identifier of the version a non-owner viewer would render when `read_mode` permits them — the version the owner has pinned for non-owner readers if one is pinned, otherwise the owner's latest. When `read_mode` is `owner` no non-owner renders any version; the field still reports which version would be served were read_mode widened. Null for a Claude Doc or a Claude Sheet; see `versions`.

  - `read_mode: "org" or "owner" or "public" or "users"`

    Who can view this Artifact: only its owner, a named set of users, every member of its organization, or anyone on the internet (`public`)

    - `"org"`

    - `"owner"`

    - `"public"`

    - `"users"`

  - `updated_at: string or null`

    Artifact last update timestamp, or null for Artifacts published before this field was recorded

    format: date-time

  - `user: object or null`

    Artifact owner with email, or null if the Artifact was published by an agent session, the owner's account has been deleted, or the owner is no longer a member of an organization the key may read

    - `id: string`

      User identifier (tagged ID)

    - `email_address: string`

      User's email address

  - `versions: array of object`

    Up to roughly 20 most-recently-published versions of this Artifact (older versions are not retained). Metadata only — use `GET /v1/compliance/apps/code/artifacts/{artifact_id}/versions/{version_id}` to download a version's content. Empty for a Claude Doc or a Claude Sheet, because their versions hold only the web page that displays them, not the Doc's text or the Sheet's data. Download a Doc's text or a Sheet's data with `GET /v1/compliance/apps/code/artifacts/{artifact_id}/content?multi_file_format=zip`.

    - `id: string`

      Opaque version identifier

    - `created_at: string or null`

      When this version was published

      format: date-time

    - `name: string`

      Artifact title at this version. Falls back to the version identifier when the title for an older version is no longer retained.

- `has_more: boolean`

  Whether `next_page` is set. May be true for a page whose next page is empty — continue until `next_page` is absent.

- `next_page: string or null`

  Token to retrieve the next page. Use this as the 'page' parameter in your next request

#### Example

```bash
curl https://api.anthropic.com/v1/compliance/apps/code/artifacts \
    -H 'anthropic-version: 2026-10-21' \
    -H "Authorization: Bearer $ANTHROPIC_COMPLIANCE_API_KEY"
```

##### Response (200)

```json
{
  "data": [
    {
      "id": "cart_01Tu9VwXyZaBcDeFgHiJkLmN",
      "artifact_type": "code",
      "name": "Team dashboard",
      "organization_uuid": "a1b2c3d4-e5f6-4789-a012-3456789abcde",
      "owner_user_id": "user_01WxYzAbCdEfGhJkMnPqRsTu",
      "published_version_id": "1741803761-9f3a",
      "read_mode": "org",
      "updated_at": "2025-03-14T09:05:17.456789Z",
      "user": {
        "id": "user_01WxYzAbCdEfGhJkMnPqRsTu",
        "email_address": "jane.doe@example.com"
      },
      "versions": [
        {
          "id": "1741803761-9f3a",
          "created_at": "2025-03-12T18:22:41.123456Z",
          "name": "Team dashboard"
        }
      ]
    }
  ],
  "has_more": true,
  "next_page": "cGFnZV90b2tlbl9leGFtcGxlXzE3MzQ1Njc4OTA="
}
```

### Download Code Artifact Version Content

**GET** `/v1/compliance/apps/code/artifacts/{artifact_id}/versions/{version_id}`

Streams the content of one version of an Artifact as the response body, in chunks with no `Content-Length`. With `multi_file_format=zip`, a version with more than one file, other than a Claude Doc's or a Claude Sheet's (an Artifact whose `artifact_type` is `claude_docs` or `claude_sheets`), comes back as a ZIP archive of its files.

Some Artifacts keep content outside their versions' files, such as data saved while people use them and files uploaded separately from a version. A download of a version does not include that content, and a ZIP archive's index, `files.json`, does not list it.

Headers: `Content-Type` (`application/zip` for a ZIP archive, otherwise the stored MIME type), `Content-Disposition: attachment; filename*=utf-8''<name>` (RFC 5987), `Cache-Control: no-store, private` and, when available, `Content-MD5` (base64). `<name>` is `{artifact_id}-{version_id}.zip` for a ZIP archive, otherwise `{artifact_id}-{version_id}.txt`, whatever the content is. `Content-MD5` is only on a single file stored uncompressed, so it is never on a ZIP archive. Check the body against it when present.

Errors specific to this download:

- `404`: the Artifact doesn't exist or the API key cannot read it, or the version is no longer kept. Older versions are dropped as new ones are published, so list the Artifact's versions again. You also get this when the organization's customer-managed encryption key can't be used. Retry once the key can be used again.
- `503`: the content can't be served right now, for example because its upload is still in progress or was abandoned. Retry with backoff.
- `422` with `error.details.error_code` `multi_file_unavailable`: the version cannot be returned as a single file, for example because it has more than one file. Add `multi_file_format=zip` when the error's message says to. A Claude Doc's or a Claude Sheet's version with more than one file gets this error with or without `multi_file_format=zip`, because it holds only the web page that displays the Doc or the Sheet. Download the Doc's text or the Sheet's data with `GET /v1/compliance/apps/code/artifacts/{artifact_id}/content?multi_file_format=zip`.
- `422` with `file_set_unavailable`: the request sets `multi_file_format=zip`, the version has more than one file, and one of them has a path the API cannot export. Do not retry.

An error after the download has started stops the body early, with the `200` status already sent. For example, this happens when a file stored compressed is too large once decompressed. A download that runs past a time limit stops the same way, so a large ZIP archive can end early, for example on a slow connection. For a single file with no `Content-MD5`, the only sign is a transfer that aborts before its last chunk, so treat a download that aborts this way as failed.

A ZIP archive of a version's files holds one top-level folder, named for the Artifact and version. That folder holds an index, `files.json`, and, under `files/`, the version's files that the archive includes. The index is written last, so treat an archive as incomplete if it cannot be opened or has no `files.json` in its top-level folder.

An archive can leave out some of the version's files, even all of them, and the response is still a `200`. Read `files` and `omitted_files` in the index to see which of them the archive holds and which it leaves out. An archive that holds no file has no `files/` folder. An Artifact can also keep content outside the version's files, and neither field shows when that is left out.

`files.json` includes these fields:

- `artifact_id`: the Artifact ID, as in the request.
- `version_id`: the version ID, as in the request.
- `title`: the title of the version in the archive, or that version's ID when no title is kept.
- `created_at`: when the version was published (RFC 3339, UTC), or null when that is not known.
- `files`: one entry for each file under `files/`, with `original_path` (the file's path in the version), `exported_as` (its path in the archive), `sha256` (lowercase hex), `size_bytes` (before compression) and `mime_type`. `exported_as` is the top-level folder, then `files/`, then `original_path`. A name that could not be saved or opened safely on every operating system is changed. Use `exported_as`, not `original_path`, to find a file in the archive.
- `omitted_files`: the version's files left out of the archive, each with `original_path`, `sha256`, `size_bytes` and `mime_type`. Some Artifacts are made from an Artifact type, which is itself an Artifact and holds files shared by everything made from it, such as the app that displays every Slides deck. Those shared files can be left out when an organization other than the Artifact's owns the type, as Anthropic does for its built-in types, or when the type has access rules the API does not recognize. Any other file the version points to in another Artifact can also be left out.

`files` and `omitted_files` together list at most 21,000 files, none over 32 MiB, and the `size_bytes` of the files in `files` add up to at most 1 GiB.

#### Path parameters

- `artifact_id: string`

  The Artifact ID (tagged ID, e.g., cart_abc123)

- `version_id: string`

  Opaque version identifier from the Artifact's `versions` list

#### Query parameters

- `multi_file_format: optional string`

  Set to `zip`, its only value, to ask for a ZIP archive with an index, `files.json`, when a version cannot be returned as a single file, such as when it has more than one file. Any other version can still come back as a single file, so check whether the file name in `Content-Disposition` ends in `.zip`. A Claude Doc's or a Claude Sheet's version never comes back as a ZIP.

#### Headers

- `"anthropic-version": string`

  The version of the Claude API to use. Send an available version on every request. A request that sends any other value, including an empty one, returns a 400 error. This endpoint treats a request that omits this header as version `2023-06-01`; some other Compliance API endpoints return a 400 error instead.

  See [API versions](https://platform.claude.com/docs/en/api/versioning?sdk=http) for the available versions.

- `"x-api-key": optional string`

#### Example

```bash
curl https://api.anthropic.com/v1/compliance/apps/code/artifacts/$ARTIFACT_ID/versions/$VERSION_ID \
    -H 'anthropic-version: 2026-10-21' \
    -H "Authorization: Bearer $ANTHROPIC_COMPLIANCE_API_KEY"
```

### Download Code Artifact Content

**GET** `/v1/compliance/apps/code/artifacts/{artifact_id}/content`

Streams an Artifact's current content as the response body, in chunks with no `Content-Length`.

For a Claude Doc (an Artifact whose `artifact_type` is `claude_docs`), the request must set `multi_file_format=zip`, and the content is the Doc's text as a ZIP archive of Word files. That ZIP has no `files.json`. It holds one Word file per text tab, in tab order, named `NN-<tab id>.docx`, where `NN` counts from `01`. A Doc with one text tab gets one file, `01-document.docx`.

For a Claude Sheet (an Artifact whose `artifact_type` is `claude_sheets`), the request must set `multi_file_format=zip` too, and the content is the Sheet's data as a ZIP archive that holds one .xlsx file, named `01-<id>.xlsx`, where `<id>` is an opaque identifier. The file has all of the Sheet's tabs and, when the Sheet has dropdowns, one more hidden tab that lists their options. It leaves out charts, conditional formatting and comments, among other things. A formula that an .xlsx file cannot hold is written as its result. If the Sheet's formulas cannot be calculated in time, every formula comes with `#VALUE!` in place of its result. That ZIP has no `files.json` either.

For any other Artifact, the download is of the latest version. With `multi_file_format=zip`, when the latest version has more than one file, it comes back as a ZIP archive of its files. Some Artifacts keep content outside their versions' files, such as data saved while people use them and files uploaded separately from a version. A single file does not include that content. A ZIP archive of a version's files includes it only if its index, `files.json`, lists it.

Headers: `Content-Type` (`application/zip` for a ZIP archive, otherwise the stored MIME type), `Content-Disposition: attachment; filename*=utf-8''<name>` (RFC 5987), `Cache-Control: no-store, private` and, when available, `Content-MD5` (base64). `<name>` is `{artifact_id}.zip` for a ZIP archive, otherwise `{artifact_id}.txt`, whatever the content is. `Content-MD5` is always on a Claude Doc's or a Claude Sheet's ZIP, only on a single file stored uncompressed, and never on a ZIP archive of a version's files. Check the body against it when present.

Errors specific to this download:

- `404`: the Artifact doesn't exist, or the API key cannot read it.
- `400` with `error.details.error_code` `cmek_key_disabled`: the organization's customer-managed encryption key can't be used, for example because it is disabled or revoked. Retry once the key can be used again.
- `503`: the content can't be produced right now. Wait the number of seconds in the `Retry-After` header, or retry with backoff when it is absent.
- `422` with `multi_file_unavailable`: the Artifact is a Claude Doc or a Claude Sheet and the request does not set `multi_file_format=zip`, or the latest version cannot be returned as a single file. Add the parameter when the error's message says to.
- `422` with `file_set_unavailable`: the request sets `multi_file_format=zip`, the Artifact is neither a Claude Doc nor a Claude Sheet, and one of the latest version's files has a path the API cannot export. Do not retry.
- `422` with `document_unavailable`: Claude Docs has no document it can export for the Doc, for example because it has no text tab or is in the trash. For a Claude Sheet, nothing can be returned as an .xlsx file, for example because the Sheet is in the trash. Retrying will not help unless that changes.
- `422` with `document_too_large`: the Doc's or the Sheet's export is over 16 MiB. Do not retry.
- `422` with `cmek_org_unsupported`: the organization uses customer-managed encryption keys and the export can't be served for it right now. Try again later, and contact Anthropic support if this continues.

An error after the download has started stops the body early, with the `200` status already sent. For example, this happens when a file stored compressed is too large once decompressed. A download that runs past a time limit stops the same way, so a large ZIP archive can end early, for example on a slow connection. For a single file with no `Content-MD5`, the only sign is a transfer that aborts before its last chunk, so treat a download that aborts this way as failed.

A ZIP archive of a version's files holds one top-level folder, named for the Artifact. That folder holds an index, `files.json`, and, under `files/`, the version's files that the archive includes. The index is written last, so treat an archive as incomplete if it cannot be opened or has no `files.json` in its top-level folder.

An archive can leave out some of the version's files, even all of them, and the response is still a `200`. Read `files` and `omitted_files` in the index to see which of them the archive holds and which it leaves out. An archive that holds no file has no `files/` folder. An Artifact can also keep content outside the version's files, and neither field shows when that is left out.

`files.json` includes these fields:

- `artifact_id`: the Artifact ID, as in the request.
- `version_id`: null.
- `title`: the title of the version in the archive, or that version's ID when no title is kept.
- `created_at`: when the version was published (RFC 3339, UTC), or null when that is not known.
- `files`: one entry for each file under `files/`, with `original_path` (the file's path in the version), `exported_as` (its path in the archive), `sha256` (lowercase hex), `size_bytes` (before compression) and `mime_type`. `exported_as` is the top-level folder, then `files/`, then `original_path`. A name that could not be saved or opened safely on every operating system is changed. Use `exported_as`, not `original_path`, to find a file in the archive.
- `omitted_files`: the version's files left out of the archive, each with `original_path`, `sha256`, `size_bytes` and `mime_type`. Some Artifacts are made from an Artifact type, which is itself an Artifact and holds files shared by everything made from it, such as the app that displays every Slides deck. Those shared files can be left out when an organization other than the Artifact's owns the type, as Anthropic does for its built-in types, or when the type has access rules the API does not recognize. Any other file the version points to in another Artifact can also be left out.

`files` and `omitted_files` together list at most 21,000 files, none over 32 MiB, and the `size_bytes` of the files in `files` add up to at most 1 GiB.

For a Claude Data dashboard (`claude_dashboards`) or a Claude Motion film (`claude_motion`), the ZIP archive also has the Artifact's content. For a dashboard, that is its page, its queries, the rows that editors saved and saved query results. For a film, that is its code, its text, the changes that editors made and a list of its media files. The content is in `files/_data.jsonl`, with one JSON object per line, each with a `type`:

- A `record` line has `collection`, `key` and `data`.
- The `end` line comes last and has `whole`.

The file is cut short at 30 MiB, at about 10,000 records or after a time limit, and the response is still a `200`. A dashboard's saved query results are cut first, then its saved rows. A film's list of media files is cut first, then its code and editors' changes. If records may be missing, the file is named `files/_data.partial.jsonl` and `whole` is `false`. These limits can change.

The file has only the current content, which can change without a new version. It omits earlier versions, a dashboard's drafts and a film's other variants. It can hold material that a film doesn't show.

It also omits uploaded files, although a record can hold an uploaded file's address or a small image, font or sound. It omits each person's private content, other organizations' saved results and any collection that the app doesn't export. Records can identify people. Saved query results contain rows fetched with one member's access to a data source. The format of `collection`, `key` and `data` is app-specific and can change without notice. Ignore unknown types and fields.

#### Path parameters

- `artifact_id: string`

  The Artifact ID (tagged ID, e.g., cart_abc123)

#### Query parameters

- `multi_file_format: optional string`

  Set to `zip`, its only value. A Claude Doc downloads only this way, as a ZIP archive of Word files, one per text tab. So does a Claude Sheet, as a ZIP archive that holds one .xlsx file. For any other Artifact, when the latest version has more than one file, it comes back as a ZIP archive of its files with an index, `files.json`. Otherwise the latest version can still come back as a single file, so check whether the file name in `Content-Disposition` ends in `.zip`.

#### Headers

- `"anthropic-version": string`

  The version of the Claude API to use. Send an available version on every request. A request that sends any other value, including an empty one, returns a 400 error. This endpoint treats a request that omits this header as version `2023-06-01`; some other Compliance API endpoints return a 400 error instead.

  See [API versions](https://platform.claude.com/docs/en/api/versioning?sdk=http) for the available versions.

- `"x-api-key": optional string`

#### Example

```bash
curl https://api.anthropic.com/v1/compliance/apps/code/artifacts/$ARTIFACT_ID/content \
    -H 'anthropic-version: 2026-10-21' \
    -H "Authorization: Bearer $ANTHROPIC_COMPLIANCE_API_KEY"
```

### Delete Code Artifact

**DELETE** `/v1/compliance/apps/code/artifacts/{artifact_id}`

Permanently deletes a Code Artifact and all its versions. This is a
destructive operation that cannot be undone. A 200 response means the
deletion is initiated and the Artifact is claimed; content removal
completes asynchronously.

Returns 404 for Artifacts that don't exist or belong to another parent
organization. Returns 404 on a repeated delete of an already-deleted
Artifact. Returns 403 with error code `deletion_not_allowed` in place of the 404
when the server cannot delete in every organization that the key reaches.

#### Path parameters

- `artifact_id: string`

  The Artifact ID (tagged ID, e.g., cart_abc123)

#### Headers

- `"anthropic-version": string`

  The version of the Claude API to use. Send an available version on every request. A request that sends any other value, including an empty one, returns a 400 error. This endpoint treats a request that omits this header as version `2023-06-01`; some other Compliance API endpoints return a 400 error instead.

  See [API versions](https://platform.claude.com/docs/en/api/versioning?sdk=http) for the available versions.

- `"x-api-key": optional string`

#### Returns

- `type: "code_artifact_deleted"`

  Constant string confirming deletion

  default: code_artifact_deleted

- `code_artifact_id: string`

  The ID of the Artifact that was deleted

- `id: string`

  **Deprecated**: Use `code_artifact_id` instead; `id` always has the same value.

  Use `code_artifact_id` instead; it has the same value.

#### Example

```bash
curl https://api.anthropic.com/v1/compliance/apps/code/artifacts/$ARTIFACT_ID \
    -X DELETE \
    -H 'anthropic-version: 2026-10-21' \
    -H "Authorization: Bearer $ANTHROPIC_COMPLIANCE_API_KEY"
```

##### Response (200)

```json
{
  "code_artifact_id": "cart_xyz789",
  "id": "cart_xyz789",
  "type": "code_artifact_deleted"
}
```