---
title: Collaborators
url: https://platform.claude.com/docs/en/api/compliance/apps/projects/collaborators
---

# Collaborators

## List project collaborators

**GET** `/v1/compliance/apps/projects/{project_id}/collaborators`

List the users, groups, and organization-wide grants on a project.

Each entry represents one active role assignment on the project. Principals
are returned as a discriminated union on `type` — an individual user, an
RBAC group, the whole organization, or all holders of an organization-level
role.

### Path parameters

- `project_id: string`

  The project ID, as the list endpoint returns it (e.g., claude_proj_abc123)

### Query parameters

- `limit: optional number`

  Maximum results (default: 20, max: 100)

  default: 20, minimum: 1, maximum: 100

- `page: optional string`

  Opaque pagination token from a previous response's `next_page` field. Pass this to retrieve the next page of results. Clients should treat this value as an opaque string and not attempt to parse or interpret its contents, as the format may change without notice.

### Headers

- `"anthropic-version": string`

  The version of the Claude API to use. Send an available version on every request. A request that sends any other value, including an empty one, returns a 400 error. This endpoint treats a request that omits this header as version `2023-06-01`; some other Compliance API endpoints return a 400 error instead.

  See [API versions](https://platform.claude.com/docs/en/api/versioning?sdk=http) for the available versions.

- `"x-api-key": optional string`

### Returns

- `data: array of User or Group or Organization or OrganizationRole`

  List of collaborators sorted chronologically by granted_at, tie break by the underlying role-assignment UUID

  - `User object`

    An individual user granted a role on a project.

    - `type: "user"`

      Discriminator marking this as an individual user collaborator

      default: user

    - `granted_at: string`

      When this collaborator was granted access (RFC 3339 format)

      format: date-time

    - `role: "admin" or "editor" or "owner" or "viewer"`

      Role granted on the project

      - `"admin"`

      - `"editor"`

      - `"owner"`

      - `"viewer"`

    - `user_id: string or null`

      Identifier of the user granted access (tagged ID), or null if their account has since been deleted

  - `Group object`

    An RBAC group granted a role on a project.

    - `type: "group"`

      Discriminator marking this as a group collaborator

      default: group

    - `granted_at: string`

      When this collaborator was granted access (RFC 3339 format)

      format: date-time

    - `group_id: string`

      Identifier of the group granted access (tagged ID)

    - `role: "admin" or "editor" or "owner" or "viewer"`

      Role granted on the project

      - `"admin"`

      - `"editor"`

      - `"owner"`

      - `"viewer"`

  - `Organization object`

    An entire organization granted a role on a project.

    - `type: "organization"`

      Discriminator marking this as an organization-wide grant

      default: organization

    - `granted_at: string`

      When this collaborator was granted access (RFC 3339 format)

      format: date-time

    - `organization_uuid: string`

      UUID of the organization granted access

    - `role: "admin" or "editor" or "owner" or "viewer"`

      Role granted on the project

      - `"admin"`

      - `"editor"`

      - `"owner"`

      - `"viewer"`

  - `OrganizationRole object`

    All holders of an organization-level role granted a role on a project.

    - `type: "organization_role"`

      Discriminator marking this as a grant to all organization members holding a specific org-level role

      default: organization_role

    - `granted_at: string`

      When this collaborator was granted access (RFC 3339 format)

      format: date-time

    - `organization_role: string`

      The organization-level role whose holders are granted access

    - `role: "admin" or "editor" or "owner" or "viewer"`

      Role granted on the project

      - `"admin"`

      - `"editor"`

      - `"owner"`

      - `"viewer"`

- `has_more: boolean`

  Whether more records exist beyond the current result set

- `next_page: string or null`

  To get the next page, use the 'next_page' from the current response as the 'page' in your next request

### Example

```bash
curl https://api.anthropic.com/v1/compliance/apps/projects/$PROJECT_ID/collaborators \
    -H 'anthropic-version: 2026-10-21' \
    -H "Authorization: Bearer $ANTHROPIC_COMPLIANCE_API_KEY"
```

#### Response (200)

```json
{
  "data": [
    {
      "granted_at": "2019-12-27T18:11:19.117Z",
      "role": "admin",
      "type": "user",
      "user_id": "user_id"
    }
  ],
  "has_more": true,
  "next_page": "next_page"
}
```

## Domain types

### Collaborator List Response

- `CollaboratorListResponse = User or Group or Organization or OrganizationRole`

  - `User object`

    An individual user granted a role on a project.

    - `type: "user"`

      Discriminator marking this as an individual user collaborator

      default: user

    - `granted_at: string`

      When this collaborator was granted access (RFC 3339 format)

      format: date-time

    - `role: "admin" or "editor" or "owner" or "viewer"`

      Role granted on the project

      - `"admin"`

      - `"editor"`

      - `"owner"`

      - `"viewer"`

    - `user_id: string or null`

      Identifier of the user granted access (tagged ID), or null if their account has since been deleted

  - `Group object`

    An RBAC group granted a role on a project.

    - `type: "group"`

      Discriminator marking this as a group collaborator

      default: group

    - `granted_at: string`

      When this collaborator was granted access (RFC 3339 format)

      format: date-time

    - `group_id: string`

      Identifier of the group granted access (tagged ID)

    - `role: "admin" or "editor" or "owner" or "viewer"`

      Role granted on the project

      - `"admin"`

      - `"editor"`

      - `"owner"`

      - `"viewer"`

  - `Organization object`

    An entire organization granted a role on a project.

    - `type: "organization"`

      Discriminator marking this as an organization-wide grant

      default: organization

    - `granted_at: string`

      When this collaborator was granted access (RFC 3339 format)

      format: date-time

    - `organization_uuid: string`

      UUID of the organization granted access

    - `role: "admin" or "editor" or "owner" or "viewer"`

      Role granted on the project

      - `"admin"`

      - `"editor"`

      - `"owner"`

      - `"viewer"`

  - `OrganizationRole object`

    All holders of an organization-level role granted a role on a project.

    - `type: "organization_role"`

      Discriminator marking this as a grant to all organization members holding a specific org-level role

      default: organization_role

    - `granted_at: string`

      When this collaborator was granted access (RFC 3339 format)

      format: date-time

    - `organization_role: string`

      The organization-level role whose holders are granted access

    - `role: "admin" or "editor" or "owner" or "viewer"`

      Role granted on the project

      - `"admin"`

      - `"editor"`

      - `"owner"`

      - `"viewer"`