---
title: Delete chat
url: https://platform.claude.com/docs/en/api/compliance/apps/chats/delete
---

# Delete chat

**DELETE** `/v1/compliance/apps/chats/{claude_chat_id}`

Permanently deletes a chat and all associated messages and
files. This is a destructive operation that cannot be undone.

A chat's remote sessions are deleted first. If that deletion cannot be
confirmed, the request returns a 503 with error code
`chat_delete_remote_sessions_unconfirmed` and leaves the chat unchanged.
You can retry the request.

## Path parameters

- `claude_chat_id: string`

  The chat ID (tagged ID, e.g., claude_chat_abc123)

## Headers

- `"anthropic-version": string`

  The version of the Claude API to use. Send an available version on every request. A request that sends any other value, including an empty one, returns a 400 error. This endpoint treats a request that omits this header as version `2023-06-01`; some other Compliance API endpoints return a 400 error instead.

  See [API versions](https://platform.claude.com/docs/en/api/versioning?sdk=http) for the available versions.

- `"x-api-key": optional string`

## Returns

- `type: optional "claude_chat_deleted"`

  Constant string confirming deletion

  default: claude_chat_deleted

- `claude_chat_id: string`

  The ID of the Claude chat that was deleted

- `id: string`

  **Deprecated**: Use `claude_chat_id` instead; `id` always has the same value.

  Use `claude_chat_id` instead; it has the same value.

## Example

```bash
curl https://api.anthropic.com/v1/compliance/apps/chats/$CLAUDE_CHAT_ID \
    -X DELETE \
    -H 'anthropic-version: 2026-10-21' \
    -H "Authorization: Bearer $ANTHROPIC_COMPLIANCE_API_KEY"
```

### Response (200)

```json
{
  "claude_chat_id": "claude_chat_abc123",
  "id": "claude_chat_abc123",
  "type": "claude_chat_deleted"
}
```