---
title: Delete Code Artifact
url: https://platform.claude.com/docs/en/api/compliance/apps/code/artifacts/delete
---

# Delete Code Artifact

**DELETE** `/v1/compliance/apps/code/artifacts/{artifact_id}`

Permanently deletes a Code Artifact and all its versions. This is a
destructive operation that cannot be undone. A 200 response means the
deletion is initiated and the Artifact is claimed; content removal
completes asynchronously.

Returns 404 for Artifacts that don't exist or belong to another parent
organization. Returns 404 on a repeated delete of an already-deleted
Artifact. Returns 403 with error code `deletion_not_allowed` in place of the 404
when the server cannot delete in every organization that the key reaches.

## Path parameters

- `artifact_id: string`

  The Artifact ID (tagged ID, e.g., cart_abc123)

## Headers

- `"anthropic-version": string`

  The version of the Claude API to use. Send an available version on every request. A request that sends any other value, including an empty one, returns a 400 error. This endpoint treats a request that omits this header as version `2023-06-01`; some other Compliance API endpoints return a 400 error instead.

  See [API versions](https://platform.claude.com/docs/en/api/versioning?sdk=http) for the available versions.

- `"x-api-key": optional string`

## Returns

- `type: "code_artifact_deleted"`

  Constant string confirming deletion

  default: code_artifact_deleted

- `code_artifact_id: string`

  The ID of the Artifact that was deleted

- `id: string`

  **Deprecated**: Use `code_artifact_id` instead; `id` always has the same value.

  Use `code_artifact_id` instead; it has the same value.

## Example

```bash
curl https://api.anthropic.com/v1/compliance/apps/code/artifacts/$ARTIFACT_ID \
    -X DELETE \
    -H 'anthropic-version: 2026-10-21' \
    -H "Authorization: Bearer $ANTHROPIC_COMPLIANCE_API_KEY"
```

### Response (200)

```json
{
  "code_artifact_id": "cart_xyz789",
  "id": "cart_xyz789",
  "type": "code_artifact_deleted"
}
```