---
title: Delete file
url: https://platform.claude.com/docs/en/api/compliance/apps/chats/files/delete
---

# Delete file

**DELETE** `/v1/compliance/apps/chats/files/{claude_file_id}`

Permanently deletes a specific file. This is a destructive
operation that cannot be undone.

## Path parameters

- `claude_file_id: string`

  The file ID (tagged ID, e.g., claude_file_abc123)

## Headers

- `"anthropic-version": string`

  The version of the Claude API to use. Send an available version on every request. A request that sends any other value, including an empty one, returns a 400 error. This endpoint treats a request that omits this header as version `2023-06-01`; some other Compliance API endpoints return a 400 error instead.

  See [API versions](https://platform.claude.com/docs/en/api/versioning?sdk=http) for the available versions.

- `"x-api-key": optional string`

## Returns

- `type: optional "claude_file_deleted"`

  Constant string confirming deletion

  default: claude_file_deleted

- `claude_file_id: string`

  The ID of the file that was deleted

- `id: string`

  **Deprecated**: Use `claude_file_id` instead; `id` always has the same value.

  Use `claude_file_id` instead; it has the same value.

## Example

```bash
curl https://api.anthropic.com/v1/compliance/apps/chats/files/$CLAUDE_FILE_ID \
    -X DELETE \
    -H 'anthropic-version: 2026-10-21' \
    -H "Authorization: Bearer $ANTHROPIC_COMPLIANCE_API_KEY"
```

### Response (200)

```json
{
  "claude_file_id": "claude_file_xyz789",
  "id": "claude_file_xyz789",
  "type": "claude_file_deleted"
}
```