---
title: Delete project
url: https://platform.claude.com/docs/en/api/compliance/apps/projects/delete
---

# Delete project

**DELETE** `/v1/compliance/apps/projects/{project_id}`

Delete a project for compliance purposes.

Hard-deletes the project and all its associated data including:

- All project documents and files
- All role assignments
- Knowledge base (if RAG is enabled)
- Sync sources

Project must have no attached chats - returns 409 if chats exist.

## Path parameters

- `project_id: string`

  The project ID, as the list endpoint returns it (e.g., claude_proj_abc123)

## Headers

- `"anthropic-version": string`

  The version of the Claude API to use. Send an available version on every request. A request that sends any other value, including an empty one, returns a 400 error. This endpoint treats a request that omits this header as version `2023-06-01`; some other Compliance API endpoints return a 400 error instead.

  See [API versions](https://platform.claude.com/docs/en/api/versioning?sdk=http) for the available versions.

- `"x-api-key": optional string`

## Returns

- `type: optional "claude_project_deleted"`

  Constant string confirming deletion.

  default: claude_project_deleted

- `claude_project_id: string`

  The ID of the Claude project that was deleted

- `id: string`

  **Deprecated**: Use `claude_project_id` instead; `id` always has the same value.

  Use `claude_project_id` instead; it has the same value.

## Example

```bash
curl https://api.anthropic.com/v1/compliance/apps/projects/$PROJECT_ID \
    -X DELETE \
    -H 'anthropic-version: 2026-10-21' \
    -H "Authorization: Bearer $ANTHROPIC_COMPLIANCE_API_KEY"
```

### Response (200)

```json
{
  "id": "id",
  "claude_project_id": "claude_project_id",
  "type": "claude_project_deleted"
}
```