---
title: Delete project document
url: https://platform.claude.com/docs/en/api/compliance/apps/projects/documents/delete
---

# Delete project document

**DELETE** `/v1/compliance/apps/projects/documents/{document_id}`

Delete a project document for compliance purposes.

Hard-deletes the project document permanently.

## Path parameters

- `document_id: string`

  The document ID (tagged ID, e.g., claude_proj_doc_abc123)

## Headers

- `"anthropic-version": string`

  The version of the Claude API to use. Send an available version on every request. A request that sends any other value, including an empty one, returns a 400 error. This endpoint treats a request that omits this header as version `2023-06-01`; some other Compliance API endpoints return a 400 error instead.

  See [API versions](https://platform.claude.com/docs/en/api/versioning?sdk=http) for the available versions.

- `"x-api-key": optional string`

## Returns

- `type: "claude_project_document_deleted"`

  Constant string confirming deletion.

  default: claude_project_document_deleted

- `claude_project_document_id: string`

  The ID of the project document that was deleted

- `id: string`

  **Deprecated**: Use `claude_project_document_id` instead; `id` always has the same value.

  Use `claude_project_document_id` instead; it has the same value.

## Example

```bash
curl https://api.anthropic.com/v1/compliance/apps/projects/documents/$DOCUMENT_ID \
    -X DELETE \
    -H 'anthropic-version: 2026-10-21' \
    -H "Authorization: Bearer $ANTHROPIC_COMPLIANCE_API_KEY"
```

### Response (200)

```json
{
  "id": "id",
  "claude_project_document_id": "claude_project_document_id",
  "type": "claude_project_document_deleted"
}
```