---
title: Documents
url: https://platform.claude.com/docs/en/api/compliance/apps/projects/documents
---

# Documents

## Get project document content

**GET** `/v1/compliance/apps/projects/documents/{document_id}`

Get detailed information for a specific project document.

### Path parameters

- `document_id: string`

  The document ID (tagged ID, e.g., claude_proj_doc_abc123)

### Headers

- `"anthropic-version": string`

  The version of the Claude API to use. Send an available version on every request. A request that sends any other value, including an empty one, returns a 400 error. This endpoint treats a request that omits this header as version `2023-06-01`; some other Compliance API endpoints return a 400 error instead.

  See [API versions](https://platform.claude.com/docs/en/api/versioning?sdk=http) for the available versions.

- `"x-api-key": optional string`

### Returns

- `id: string`

  Project document identifier (tagged ID)

- `content: string`

  Document text content

- `created_at: string`

  Document creation timestamp

  format: date-time

- `filename: string`

  Document filename

- `user: object or null`

  Document creator information, or null if the creator's account has been deleted or the creator is no longer a member of an organization the key may read

  - `id: string`

    User identifier (tagged ID)

  - `email_address: string`

    User's email address

### Example

```bash
curl https://api.anthropic.com/v1/compliance/apps/projects/documents/$DOCUMENT_ID \
    -H 'anthropic-version: 2026-10-21' \
    -H "Authorization: Bearer $ANTHROPIC_COMPLIANCE_API_KEY"
```

#### Response (200)

```json
{
  "id": "claude_proj_doc_01Qr8StUvWxYzAbCdEfGhJjK",
  "content": "# Design notes\n\n- Item one\n- Item two\n",
  "created_at": "2025-03-12T18:22:41.123456Z",
  "filename": "design-notes.txt",
  "user": {
    "id": "user_01WxYzAbCdEfGhJkMnPqRsTu",
    "email_address": "jane.doe@example.com"
  }
}
```

## Get project document metadata

**GET** `/v1/compliance/apps/projects/documents/{document_id}/metadata`

Returns metadata for a project document, without the content body.

Use the sibling `GET /v1/compliance/apps/projects/documents/{document_id}`
endpoint to fetch the document text. The `md5` and `size_bytes`
fields here are computed over the UTF-8 encoding of that text, so a DLP
consumer can dedupe or match hashes without downloading every document.

### Path parameters

- `document_id: string`

  The document ID (tagged ID, e.g., claude_proj_doc_abc123)

### Headers

- `"anthropic-version": string`

  The version of the Claude API to use. Send an available version on every request. A request that sends any other value, including an empty one, returns a 400 error. This endpoint treats a request that omits this header as version `2023-06-01`; some other Compliance API endpoints return a 400 error instead.

  See [API versions](https://platform.claude.com/docs/en/api/versioning?sdk=http) for the available versions.

- `"x-api-key": optional string`

### Returns

- `id: string`

  Project document identifier (tagged ID)

- `claude_project_id: string`

  The project this document belongs to

- `created_at: string`

  Document creation timestamp

  format: date-time

- `filename: string`

  Document filename

- `md5: string`

  Lowercase hex MD5 of the document content (UTF-8 encoded). Matches the `content` field returned by the sibling content endpoint.

- `mime_type: "text/plain"`

  MIME type of the document content, always plain text

  default: text/plain

- `size_bytes: number`

  Size in bytes of the document content (UTF-8 encoded)

- `user: object or null`

  Document creator information, or null if the creator's account has been deleted or the creator is no longer a member of an organization the key may read

  - `id: string`

    User identifier (tagged ID)

  - `email_address: string`

    User's email address

### Example

```bash
curl https://api.anthropic.com/v1/compliance/apps/projects/documents/$DOCUMENT_ID/metadata \
    -H 'anthropic-version: 2026-10-21' \
    -H "Authorization: Bearer $ANTHROPIC_COMPLIANCE_API_KEY"
```

#### Response (200)

```json
{
  "id": "id",
  "claude_project_id": "claude_project_id",
  "created_at": "2019-12-27T18:11:19.117Z",
  "filename": "filename",
  "md5": "md5",
  "mime_type": "text/plain",
  "size_bytes": 0,
  "user": {
    "id": "user_01WxYzAbCdEfGhJkMnPqRsTu",
    "email_address": "jane.doe@example.com"
  }
}
```

## Delete project document

**DELETE** `/v1/compliance/apps/projects/documents/{document_id}`

Delete a project document for compliance purposes.

Hard-deletes the project document permanently.

### Path parameters

- `document_id: string`

  The document ID (tagged ID, e.g., claude_proj_doc_abc123)

### Headers

- `"anthropic-version": string`

  The version of the Claude API to use. Send an available version on every request. A request that sends any other value, including an empty one, returns a 400 error. This endpoint treats a request that omits this header as version `2023-06-01`; some other Compliance API endpoints return a 400 error instead.

  See [API versions](https://platform.claude.com/docs/en/api/versioning?sdk=http) for the available versions.

- `"x-api-key": optional string`

### Returns

- `type: "claude_project_document_deleted"`

  Constant string confirming deletion.

  default: claude_project_document_deleted

- `claude_project_document_id: string`

  The ID of the project document that was deleted

- `id: string`

  **Deprecated**: Use `claude_project_document_id` instead; `id` always has the same value.

  Use `claude_project_document_id` instead; it has the same value.

### Example

```bash
curl https://api.anthropic.com/v1/compliance/apps/projects/documents/$DOCUMENT_ID \
    -X DELETE \
    -H 'anthropic-version: 2026-10-21' \
    -H "Authorization: Bearer $ANTHROPIC_COMPLIANCE_API_KEY"
```

#### Response (200)

```json
{
  "id": "id",
  "claude_project_document_id": "claude_project_document_id",
  "type": "claude_project_document_deleted"
}
```

## Domain types

### Document Retrieve Response

- `DocumentRetrieveResponse object`

  Project document information for compliance responses.

  - `id: string`

    Project document identifier (tagged ID)

  - `content: string`

    Document text content

  - `created_at: string`

    Document creation timestamp

    format: date-time

  - `filename: string`

    Document filename

  - `user: object or null`

    Document creator information, or null if the creator's account has been deleted or the creator is no longer a member of an organization the key may read

    - `id: string`

      User identifier (tagged ID)

    - `email_address: string`

      User's email address

### Document Delete Response

- `DocumentDeleteResponse object`

  Response for deleting a project document.

  - `type: "claude_project_document_deleted"`

    Constant string confirming deletion.

    default: claude_project_document_deleted

  - `claude_project_document_id: string`

    The ID of the project document that was deleted

  - `id: string`

    **Deprecated**: Use `claude_project_document_id` instead; `id` always has the same value.

    Use `claude_project_document_id` instead; it has the same value.

### Document Metadata Response

- `DocumentMetadataResponse object`

  Project document metadata for GET /v1/compliance/apps/projects/documents/{document_id}/metadata.

  Returns metadata only. Use the sibling endpoint (without `/metadata`)
  to fetch the document text content.

  - `id: string`

    Project document identifier (tagged ID)

  - `claude_project_id: string`

    The project this document belongs to

  - `created_at: string`

    Document creation timestamp

    format: date-time

  - `filename: string`

    Document filename

  - `md5: string`

    Lowercase hex MD5 of the document content (UTF-8 encoded). Matches the `content` field returned by the sibling content endpoint.

  - `mime_type: "text/plain"`

    MIME type of the document content, always plain text

    default: text/plain

  - `size_bytes: number`

    Size in bytes of the document content (UTF-8 encoded)

  - `user: object or null`

    Document creator information, or null if the creator's account has been deleted or the creator is no longer a member of an organization the key may read

    - `id: string`

      User identifier (tagged ID)

    - `email_address: string`

      User's email address