---
title: Download a Claude-generated file
url: https://platform.claude.com/docs/en/api/compliance/apps/chats/generated_files/download
---

# Download a Claude-generated file

**GET** `/v1/compliance/apps/chats/generated-files/{claude_gen_file_id}/content`

Downloads the binary content of a file the assistant created via tool use.

## Path parameters

- `claude_gen_file_id: string`

  The generated-file id (e.g., 'claude_gen_file_abc123') as returned in `chat_messages[].generated_files[].id` from `GET /v1/compliance/apps/chats/{claude_chat_id}/messages`. Treat it as an opaque string; every id listed there is accepted.

## Headers

- `"anthropic-version": string`

  The version of the Claude API to use. Send an available version on every request. A request that sends any other value, including an empty one, returns a 400 error. This endpoint treats a request that omits this header as version `2023-06-01`; some other Compliance API endpoints return a 400 error instead.

  See [API versions](https://platform.claude.com/docs/en/api/versioning?sdk=http) for the available versions.

- `"x-api-key": optional string`

## Example

```bash
curl https://api.anthropic.com/v1/compliance/apps/chats/generated-files/$CLAUDE_GEN_FILE_ID/content \
    -H 'anthropic-version: 2026-10-21' \
    -H "Authorization: Bearer $ANTHROPIC_COMPLIANCE_API_KEY"
```