---
title: Download artifact content
url: https://platform.claude.com/docs/en/api/compliance/apps/artifacts/download
---

# Download artifact content

**GET** `/v1/compliance/apps/artifacts/{artifact_version_id}/content`

Download the content of an artifact version for compliance purposes.

Returns the full text content of the artifact version.

## Path parameters

- `artifact_version_id: string`

  The artifact version ID (tagged ID, e.g., claude_artifact_version_abc123)

## Headers

- `"anthropic-version": string`

  The version of the Claude API to use. Send an available version on every request. A request that sends any other value, including an empty one, returns a 400 error. This endpoint treats a request that omits this header as version `2023-06-01`; some other Compliance API endpoints return a 400 error instead.

  See [API versions](https://platform.claude.com/docs/en/api/versioning?sdk=http) for the available versions.

- `"x-api-key": optional string`

## Example

```bash
curl https://api.anthropic.com/v1/compliance/apps/artifacts/$ARTIFACT_VERSION_ID/content \
    -H 'anthropic-version: 2026-10-21' \
    -H "Authorization: Bearer $ANTHROPIC_COMPLIANCE_API_KEY"
```