---
title: Download Code Artifact Content
url: https://platform.claude.com/docs/en/api/compliance/apps/code/artifacts/download
---

# Download Code Artifact Content

**GET** `/v1/compliance/apps/code/artifacts/{artifact_id}/content`

Streams an Artifact's current content as the response body, in chunks with no `Content-Length`.

For a Claude Doc (an Artifact whose `artifact_type` is `claude_docs`), the request must set `multi_file_format=zip`, and the content is the Doc's text as a ZIP archive of Word files. That ZIP has no `files.json`. It holds one Word file per text tab, in tab order, named `NN-<tab id>.docx`, where `NN` counts from `01`. A Doc with one text tab gets one file, `01-document.docx`.

For a Claude Sheet (an Artifact whose `artifact_type` is `claude_sheets`), the request must set `multi_file_format=zip` too, and the content is the Sheet's data as a ZIP archive that holds one .xlsx file, named `01-<id>.xlsx`, where `<id>` is an opaque identifier. The file has all of the Sheet's tabs and, when the Sheet has dropdowns, one more hidden tab that lists their options. It leaves out charts, conditional formatting and comments, among other things. A formula that an .xlsx file cannot hold is written as its result. If the Sheet's formulas cannot be calculated in time, every formula comes with `#VALUE!` in place of its result. That ZIP has no `files.json` either.

For any other Artifact, the download is of the latest version. With `multi_file_format=zip`, when the latest version has more than one file, it comes back as a ZIP archive of its files. Some Artifacts keep content outside their versions' files, such as data saved while people use them and files uploaded separately from a version. A single file does not include that content. A ZIP archive of a version's files includes it only if its index, `files.json`, lists it.

Headers: `Content-Type` (`application/zip` for a ZIP archive, otherwise the stored MIME type), `Content-Disposition: attachment; filename*=utf-8''<name>` (RFC 5987), `Cache-Control: no-store, private` and, when available, `Content-MD5` (base64). `<name>` is `{artifact_id}.zip` for a ZIP archive, otherwise `{artifact_id}.txt`, whatever the content is. `Content-MD5` is always on a Claude Doc's or a Claude Sheet's ZIP, only on a single file stored uncompressed, and never on a ZIP archive of a version's files. Check the body against it when present.

Errors specific to this download:

- `404`: the Artifact doesn't exist, or the API key cannot read it.
- `400` with `error.details.error_code` `cmek_key_disabled`: the organization's customer-managed encryption key can't be used, for example because it is disabled or revoked. Retry once the key can be used again.
- `503`: the content can't be produced right now. Wait the number of seconds in the `Retry-After` header, or retry with backoff when it is absent.
- `422` with `multi_file_unavailable`: the Artifact is a Claude Doc or a Claude Sheet and the request does not set `multi_file_format=zip`, or the latest version cannot be returned as a single file. Add the parameter when the error's message says to.
- `422` with `file_set_unavailable`: the request sets `multi_file_format=zip`, the Artifact is neither a Claude Doc nor a Claude Sheet, and one of the latest version's files has a path the API cannot export. Do not retry.
- `422` with `document_unavailable`: Claude Docs has no document it can export for the Doc, for example because it has no text tab or is in the trash. For a Claude Sheet, nothing can be returned as an .xlsx file, for example because the Sheet is in the trash. Retrying will not help unless that changes.
- `422` with `document_too_large`: the Doc's or the Sheet's export is over 16 MiB. Do not retry.
- `422` with `cmek_org_unsupported`: the organization uses customer-managed encryption keys and the export can't be served for it right now. Try again later, and contact Anthropic support if this continues.

An error after the download has started stops the body early, with the `200` status already sent. For example, this happens when a file stored compressed is too large once decompressed. A download that runs past a time limit stops the same way, so a large ZIP archive can end early, for example on a slow connection. For a single file with no `Content-MD5`, the only sign is a transfer that aborts before its last chunk, so treat a download that aborts this way as failed.

A ZIP archive of a version's files holds one top-level folder, named for the Artifact. That folder holds an index, `files.json`, and, under `files/`, the version's files that the archive includes. The index is written last, so treat an archive as incomplete if it cannot be opened or has no `files.json` in its top-level folder.

An archive can leave out some of the version's files, even all of them, and the response is still a `200`. Read `files` and `omitted_files` in the index to see which of them the archive holds and which it leaves out. An archive that holds no file has no `files/` folder. An Artifact can also keep content outside the version's files, and neither field shows when that is left out.

`files.json` includes these fields:

- `artifact_id`: the Artifact ID, as in the request.
- `version_id`: null.
- `title`: the title of the version in the archive, or that version's ID when no title is kept.
- `created_at`: when the version was published (RFC 3339, UTC), or null when that is not known.
- `files`: one entry for each file under `files/`, with `original_path` (the file's path in the version), `exported_as` (its path in the archive), `sha256` (lowercase hex), `size_bytes` (before compression) and `mime_type`. `exported_as` is the top-level folder, then `files/`, then `original_path`. A name that could not be saved or opened safely on every operating system is changed. Use `exported_as`, not `original_path`, to find a file in the archive.
- `omitted_files`: the version's files left out of the archive, each with `original_path`, `sha256`, `size_bytes` and `mime_type`. Some Artifacts are made from an Artifact type, which is itself an Artifact and holds files shared by everything made from it, such as the app that displays every Slides deck. Those shared files can be left out when an organization other than the Artifact's owns the type, as Anthropic does for its built-in types, or when the type has access rules the API does not recognize. Any other file the version points to in another Artifact can also be left out.

`files` and `omitted_files` together list at most 21,000 files, none over 32 MiB, and the `size_bytes` of the files in `files` add up to at most 1 GiB.

For a Claude Data dashboard (`claude_dashboards`) or a Claude Motion film (`claude_motion`), the ZIP archive also has the Artifact's content. For a dashboard, that is its page, its queries, the rows that editors saved and saved query results. For a film, that is its code, its text, the changes that editors made and a list of its media files. The content is in `files/_data.jsonl`, with one JSON object per line, each with a `type`:

- A `record` line has `collection`, `key` and `data`.
- The `end` line comes last and has `whole`.

The file is cut short at 30 MiB, at about 10,000 records or after a time limit, and the response is still a `200`. A dashboard's saved query results are cut first, then its saved rows. A film's list of media files is cut first, then its code and editors' changes. If records may be missing, the file is named `files/_data.partial.jsonl` and `whole` is `false`. These limits can change.

The file has only the current content, which can change without a new version. It omits earlier versions, a dashboard's drafts and a film's other variants. It can hold material that a film doesn't show.

It also omits uploaded files, although a record can hold an uploaded file's address or a small image, font or sound. It omits each person's private content, other organizations' saved results and any collection that the app doesn't export. Records can identify people. Saved query results contain rows fetched with one member's access to a data source. The format of `collection`, `key` and `data` is app-specific and can change without notice. Ignore unknown types and fields.

## Path parameters

- `artifact_id: string`

  The Artifact ID (tagged ID, e.g., cart_abc123)

## Query parameters

- `multi_file_format: optional string`

  Set to `zip`, its only value. A Claude Doc downloads only this way, as a ZIP archive of Word files, one per text tab. So does a Claude Sheet, as a ZIP archive that holds one .xlsx file. For any other Artifact, when the latest version has more than one file, it comes back as a ZIP archive of its files with an index, `files.json`. Otherwise the latest version can still come back as a single file, so check whether the file name in `Content-Disposition` ends in `.zip`.

## Headers

- `"anthropic-version": string`

  The version of the Claude API to use. Send an available version on every request. A request that sends any other value, including an empty one, returns a 400 error. This endpoint treats a request that omits this header as version `2023-06-01`; some other Compliance API endpoints return a 400 error instead.

  See [API versions](https://platform.claude.com/docs/en/api/versioning?sdk=http) for the available versions.

- `"x-api-key": optional string`

## Example

```bash
curl https://api.anthropic.com/v1/compliance/apps/code/artifacts/$ARTIFACT_ID/content \
    -H 'anthropic-version: 2026-10-21' \
    -H "Authorization: Bearer $ANTHROPIC_COMPLIANCE_API_KEY"
```