---
title: Download Code Artifact Version Content
url: https://platform.claude.com/docs/en/api/compliance/apps/code/artifacts/retrieve_version
---

# Download Code Artifact Version Content

**GET** `/v1/compliance/apps/code/artifacts/{artifact_id}/versions/{version_id}`

Streams the content of one version of an Artifact as the response body, in chunks with no `Content-Length`. With `multi_file_format=zip`, a version with more than one file, other than a Claude Doc's or a Claude Sheet's (an Artifact whose `artifact_type` is `claude_docs` or `claude_sheets`), comes back as a ZIP archive of its files.

Some Artifacts keep content outside their versions' files, such as data saved while people use them and files uploaded separately from a version. A download of a version does not include that content, and a ZIP archive's index, `files.json`, does not list it.

Headers: `Content-Type` (`application/zip` for a ZIP archive, otherwise the stored MIME type), `Content-Disposition: attachment; filename*=utf-8''<name>` (RFC 5987), `Cache-Control: no-store, private` and, when available, `Content-MD5` (base64). `<name>` is `{artifact_id}-{version_id}.zip` for a ZIP archive, otherwise `{artifact_id}-{version_id}.txt`, whatever the content is. `Content-MD5` is only on a single file stored uncompressed, so it is never on a ZIP archive. Check the body against it when present.

Errors specific to this download:

- `404`: the Artifact doesn't exist or the API key cannot read it, or the version is no longer kept. Older versions are dropped as new ones are published, so list the Artifact's versions again. You also get this when the organization's customer-managed encryption key can't be used. Retry once the key can be used again.
- `503`: the content can't be served right now, for example because its upload is still in progress or was abandoned. Retry with backoff.
- `422` with `error.details.error_code` `multi_file_unavailable`: the version cannot be returned as a single file, for example because it has more than one file. Add `multi_file_format=zip` when the error's message says to. A Claude Doc's or a Claude Sheet's version with more than one file gets this error with or without `multi_file_format=zip`, because it holds only the web page that displays the Doc or the Sheet. Download the Doc's text or the Sheet's data with `GET /v1/compliance/apps/code/artifacts/{artifact_id}/content?multi_file_format=zip`.
- `422` with `file_set_unavailable`: the request sets `multi_file_format=zip`, the version has more than one file, and one of them has a path the API cannot export. Do not retry.

An error after the download has started stops the body early, with the `200` status already sent. For example, this happens when a file stored compressed is too large once decompressed. A download that runs past a time limit stops the same way, so a large ZIP archive can end early, for example on a slow connection. For a single file with no `Content-MD5`, the only sign is a transfer that aborts before its last chunk, so treat a download that aborts this way as failed.

A ZIP archive of a version's files holds one top-level folder, named for the Artifact and version. That folder holds an index, `files.json`, and, under `files/`, the version's files that the archive includes. The index is written last, so treat an archive as incomplete if it cannot be opened or has no `files.json` in its top-level folder.

An archive can leave out some of the version's files, even all of them, and the response is still a `200`. Read `files` and `omitted_files` in the index to see which of them the archive holds and which it leaves out. An archive that holds no file has no `files/` folder. An Artifact can also keep content outside the version's files, and neither field shows when that is left out.

`files.json` includes these fields:

- `artifact_id`: the Artifact ID, as in the request.
- `version_id`: the version ID, as in the request.
- `title`: the title of the version in the archive, or that version's ID when no title is kept.
- `created_at`: when the version was published (RFC 3339, UTC), or null when that is not known.
- `files`: one entry for each file under `files/`, with `original_path` (the file's path in the version), `exported_as` (its path in the archive), `sha256` (lowercase hex), `size_bytes` (before compression) and `mime_type`. `exported_as` is the top-level folder, then `files/`, then `original_path`. A name that could not be saved or opened safely on every operating system is changed. Use `exported_as`, not `original_path`, to find a file in the archive.
- `omitted_files`: the version's files left out of the archive, each with `original_path`, `sha256`, `size_bytes` and `mime_type`. Some Artifacts are made from an Artifact type, which is itself an Artifact and holds files shared by everything made from it, such as the app that displays every Slides deck. Those shared files can be left out when an organization other than the Artifact's owns the type, as Anthropic does for its built-in types, or when the type has access rules the API does not recognize. Any other file the version points to in another Artifact can also be left out.

`files` and `omitted_files` together list at most 21,000 files, none over 32 MiB, and the `size_bytes` of the files in `files` add up to at most 1 GiB.

## Path parameters

- `artifact_id: string`

  The Artifact ID (tagged ID, e.g., cart_abc123)

- `version_id: string`

  Opaque version identifier from the Artifact's `versions` list

## Query parameters

- `multi_file_format: optional string`

  Set to `zip`, its only value, to ask for a ZIP archive with an index, `files.json`, when a version cannot be returned as a single file, such as when it has more than one file. Any other version can still come back as a single file, so check whether the file name in `Content-Disposition` ends in `.zip`. A Claude Doc's or a Claude Sheet's version never comes back as a ZIP.

## Headers

- `"anthropic-version": string`

  The version of the Claude API to use. Send an available version on every request. A request that sends any other value, including an empty one, returns a 400 error. This endpoint treats a request that omits this header as version `2023-06-01`; some other Compliance API endpoints return a 400 error instead.

  See [API versions](https://platform.claude.com/docs/en/api/versioning?sdk=http) for the available versions.

- `"x-api-key": optional string`

## Example

```bash
curl https://api.anthropic.com/v1/compliance/apps/code/artifacts/$ARTIFACT_ID/versions/$VERSION_ID \
    -H 'anthropic-version: 2026-10-21' \
    -H "Authorization: Bearer $ANTHROPIC_COMPLIANCE_API_KEY"
```