---
title: Download file content
url: https://platform.claude.com/docs/en/api/compliance/apps/chats/files/download
---

# Download file content

**GET** `/v1/compliance/apps/chats/files/{claude_file_id}/content`

Downloads the binary content of a file referenced in chat messages.

An image file created on or after December 15, 2026 (UTC) downloads as the original
file, in its own format, with any embedded metadata such as location or Content
Credentials. An older image file, or one whose original is unavailable, usually
downloads as a JPEG copy, which may be resized and has no such metadata.

## Path parameters

- `claude_file_id: string`

  The file ID (tagged ID, e.g., claude_file_abc123). Also use this endpoint for the id of any `project_file` that a project's attachments endpoint returns.

## Headers

- `"anthropic-version": string`

  The version of the Claude API to use. Send an available version on every request. A request that sends any other value, including an empty one, returns a 400 error. This endpoint treats a request that omits this header as version `2023-06-01`; some other Compliance API endpoints return a 400 error instead.

  See [API versions](https://platform.claude.com/docs/en/api/versioning?sdk=http) for the available versions.

- `"x-api-key": optional string`

## Example

```bash
curl https://api.anthropic.com/v1/compliance/apps/chats/files/$CLAUDE_FILE_ID/content \
    -H 'anthropic-version: 2026-10-21' \
    -H "Authorization: Bearer $ANTHROPIC_COMPLIANCE_API_KEY"
```