---
title: Files
url: https://platform.claude.com/docs/en/api/compliance/apps/chats/files
---

# Files

## Get file metadata

**GET** `/v1/compliance/apps/chats/files/{claude_file_id}`

Retrieves metadata for a file referenced in chat messages, without
downloading the file content. Use the sibling `/content` endpoint to
download the bytes.

### Path parameters

- `claude_file_id: string`

  The file ID (tagged ID, e.g., claude_file_abc123). Also use this endpoint for the id of any `project_file` that a project's attachments endpoint returns.

### Headers

- `"anthropic-version": string`

  The version of the Claude API to use. Send an available version on every request. A request that sends any other value, including an empty one, returns a 400 error. This endpoint treats a request that omits this header as version `2023-06-01`; some other Compliance API endpoints return a 400 error instead.

  See [API versions](https://platform.claude.com/docs/en/api/versioning?sdk=http) for the available versions.

- `"x-api-key": optional string`

### Returns

- `id: string`

  File ID

- `claude_chat_ids: array of string`

  Chats this file is attached to. A file can be referenced by messages across multiple chats.

- `created_at: string`

  File creation timestamp

  format: date-time

- `filename: string or null`

  Display name of the file, if set

- `md5: string or null`

  Lowercase hex MD5 of the file's preferred downloadable variant, as recorded at upload time. Null when no stored hash is available. The sibling `/content` endpoint also sets a `Content-MD5` header (base64 per RFC 1864) computed over the exact served bytes; when the two disagree, the header is authoritative.

- `message_ids: array of string`

  Chat message IDs this file is attached to. A file can be referenced by multiple messages.

- `mime_type: string or null`

  MIME type of the file's preferred downloadable variant (e.g. 'application/pdf'). May be null for files with no downloadable content (e.g. code-interpreter outputs).

- `purview_sensitivity_labels: Found or NotApplicable or Unreadable or NotChecked or null`

  The Microsoft Purview sensitivity labels that the file had when it was uploaded. Null when no answer is available, for example because Anthropic had not enabled this field for the organization when the file was uploaded, and always for a project file. Only `found` with an empty `labels` means that the file had no label. `found` alone does not mean that the file had one, so a rule that looks for labeled files must test the entries of `labels` and not only `type`. Treat a `type` that you do not recognize as an answer that is not known. The values come from unsigned text inside the file, so they are a signal to alert on and not proof of how the file is classified.

  - `Found object`

    The file's labels were read. If `labels` is empty, every place where a file of this type can store a label was read, and the file has no label other than ones marked disabled or removed.

    - `type: optional "found"`

      default: found

    - `labels: optional array of object`

      The labels that the file applies, in no particular order: at most 16, and no two with the same `label_id` and `entra_tenant_id`. If there is at least one, others may exist, because part of the file could not be read, the file names more than 16, or an ID in it is not a GUID.

      - `label_id: string`

        ID of the label in Microsoft Purview, a lowercase GUID.

      - `entra_tenant_id: optional string or null`

        Directory (tenant) ID of the Microsoft Entra tenant that the label belongs to, a lowercase GUID. Null or absent when the file does not name exactly one tenant for the label, or names something that is not a GUID.

      - `has_protection: optional boolean or null`

        Whether the file says that the label encrypts it. Null or absent when the file does not say.

      - `label_name: optional string or null`

        The name that the file gives the label, at most 256 characters. Returned only in file metadata and on the files of chat messages, not in the Activity Feed. It can differ from the label's display name in Microsoft Purview, so use `label_id` to look that up. Null or absent when no name was recorded, for example because the file stores no usable name or was uploaded before Anthropic began recording names.

      - `set_at: optional string or null`

        When the file says the label was applied, in UTC and whole seconds. Null or absent when it gives no time that can be read.

        format: date-time

  - `NotApplicable object`

    Labels are not read from files of this type, whether or not such a file could hold one.

    - `type: optional "not_applicable"`

      default: not_applicable

  - `Unreadable object`

    No label could be read because of the file itself, for example because it is damaged or in an older Office format such as .doc.

    - `type: optional "unreadable"`

      default: unreadable

  - `NotChecked object`

    The read was not made or not completed for a reason that has nothing to do with the file's content, such as a timeout.

    - `type: optional "not_checked"`

      default: not_checked

- `size_bytes: number or null`

  Size in bytes of the file's preferred downloadable variant, if known

### Example

```bash
curl https://api.anthropic.com/v1/compliance/apps/chats/files/$CLAUDE_FILE_ID \
    -H 'anthropic-version: 2026-10-21' \
    -H "Authorization: Bearer $ANTHROPIC_COMPLIANCE_API_KEY"
```

#### Response (200)

```json
{
  "id": "claude_file_xyz789",
  "filename": "quarterly_report.pdf",
  "mime_type": "application/pdf",
  "size_bytes": 1048576,
  "md5": "5d41402abc4b2a76b9719d911017c592",
  "created_at": "2024-01-15T10:30:00Z",
  "message_ids": [
    "claude_chat_msg_abc123"
  ],
  "claude_chat_ids": [
    "claude_chat_def456"
  ]
}
```

## Delete file

**DELETE** `/v1/compliance/apps/chats/files/{claude_file_id}`

Permanently deletes a specific file. This is a destructive
operation that cannot be undone.

### Path parameters

- `claude_file_id: string`

  The file ID (tagged ID, e.g., claude_file_abc123)

### Headers

- `"anthropic-version": string`

  The version of the Claude API to use. Send an available version on every request. A request that sends any other value, including an empty one, returns a 400 error. This endpoint treats a request that omits this header as version `2023-06-01`; some other Compliance API endpoints return a 400 error instead.

  See [API versions](https://platform.claude.com/docs/en/api/versioning?sdk=http) for the available versions.

- `"x-api-key": optional string`

### Returns

- `type: optional "claude_file_deleted"`

  Constant string confirming deletion

  default: claude_file_deleted

- `claude_file_id: string`

  The ID of the file that was deleted

- `id: string`

  **Deprecated**: Use `claude_file_id` instead; `id` always has the same value.

  Use `claude_file_id` instead; it has the same value.

### Example

```bash
curl https://api.anthropic.com/v1/compliance/apps/chats/files/$CLAUDE_FILE_ID \
    -X DELETE \
    -H 'anthropic-version: 2026-10-21' \
    -H "Authorization: Bearer $ANTHROPIC_COMPLIANCE_API_KEY"
```

#### Response (200)

```json
{
  "claude_file_id": "claude_file_xyz789",
  "id": "claude_file_xyz789",
  "type": "claude_file_deleted"
}
```

## Download file content

**GET** `/v1/compliance/apps/chats/files/{claude_file_id}/content`

Downloads the binary content of a file referenced in chat messages.

An image file created on or after December 15, 2026 (UTC) downloads as the original
file, in its own format, with any embedded metadata such as location or Content
Credentials. An older image file, or one whose original is unavailable, usually
downloads as a JPEG copy, which may be resized and has no such metadata.

### Path parameters

- `claude_file_id: string`

  The file ID (tagged ID, e.g., claude_file_abc123). Also use this endpoint for the id of any `project_file` that a project's attachments endpoint returns.

### Headers

- `"anthropic-version": string`

  The version of the Claude API to use. Send an available version on every request. A request that sends any other value, including an empty one, returns a 400 error. This endpoint treats a request that omits this header as version `2023-06-01`; some other Compliance API endpoints return a 400 error instead.

  See [API versions](https://platform.claude.com/docs/en/api/versioning?sdk=http) for the available versions.

- `"x-api-key": optional string`

### Example

```bash
curl https://api.anthropic.com/v1/compliance/apps/chats/files/$CLAUDE_FILE_ID/content \
    -H 'anthropic-version: 2026-10-21' \
    -H "Authorization: Bearer $ANTHROPIC_COMPLIANCE_API_KEY"
```

## Domain types

### File Retrieve Response

- `FileRetrieveResponse object`

  File metadata for GET /v1/compliance/apps/chats/files/{claude_file_id}.

  Returns metadata only. Use the sibling `/content` endpoint to download
  the file bytes.

  - `id: string`

    File ID

  - `claude_chat_ids: array of string`

    Chats this file is attached to. A file can be referenced by messages across multiple chats.

  - `created_at: string`

    File creation timestamp

    format: date-time

  - `filename: string or null`

    Display name of the file, if set

  - `md5: string or null`

    Lowercase hex MD5 of the file's preferred downloadable variant, as recorded at upload time. Null when no stored hash is available. The sibling `/content` endpoint also sets a `Content-MD5` header (base64 per RFC 1864) computed over the exact served bytes; when the two disagree, the header is authoritative.

  - `message_ids: array of string`

    Chat message IDs this file is attached to. A file can be referenced by multiple messages.

  - `mime_type: string or null`

    MIME type of the file's preferred downloadable variant (e.g. 'application/pdf'). May be null for files with no downloadable content (e.g. code-interpreter outputs).

  - `purview_sensitivity_labels: Found or NotApplicable or Unreadable or NotChecked or null`

    The Microsoft Purview sensitivity labels that the file had when it was uploaded. Null when no answer is available, for example because Anthropic had not enabled this field for the organization when the file was uploaded, and always for a project file. Only `found` with an empty `labels` means that the file had no label. `found` alone does not mean that the file had one, so a rule that looks for labeled files must test the entries of `labels` and not only `type`. Treat a `type` that you do not recognize as an answer that is not known. The values come from unsigned text inside the file, so they are a signal to alert on and not proof of how the file is classified.

    - `Found object`

      The file's labels were read. If `labels` is empty, every place where a file of this type can store a label was read, and the file has no label other than ones marked disabled or removed.

      - `type: optional "found"`

        default: found

      - `labels: optional array of object`

        The labels that the file applies, in no particular order: at most 16, and no two with the same `label_id` and `entra_tenant_id`. If there is at least one, others may exist, because part of the file could not be read, the file names more than 16, or an ID in it is not a GUID.

        - `label_id: string`

          ID of the label in Microsoft Purview, a lowercase GUID.

        - `entra_tenant_id: optional string or null`

          Directory (tenant) ID of the Microsoft Entra tenant that the label belongs to, a lowercase GUID. Null or absent when the file does not name exactly one tenant for the label, or names something that is not a GUID.

        - `has_protection: optional boolean or null`

          Whether the file says that the label encrypts it. Null or absent when the file does not say.

        - `label_name: optional string or null`

          The name that the file gives the label, at most 256 characters. Returned only in file metadata and on the files of chat messages, not in the Activity Feed. It can differ from the label's display name in Microsoft Purview, so use `label_id` to look that up. Null or absent when no name was recorded, for example because the file stores no usable name or was uploaded before Anthropic began recording names.

        - `set_at: optional string or null`

          When the file says the label was applied, in UTC and whole seconds. Null or absent when it gives no time that can be read.

          format: date-time

    - `NotApplicable object`

      Labels are not read from files of this type, whether or not such a file could hold one.

      - `type: optional "not_applicable"`

        default: not_applicable

    - `Unreadable object`

      No label could be read because of the file itself, for example because it is damaged or in an older Office format such as .doc.

      - `type: optional "unreadable"`

        default: unreadable

    - `NotChecked object`

      The read was not made or not completed for a reason that has nothing to do with the file's content, such as a timeout.

      - `type: optional "not_checked"`

        default: not_checked

  - `size_bytes: number or null`

    Size in bytes of the file's preferred downloadable variant, if known

### File Delete Response

- `FileDeleteResponse object`

  Response for deleting a compliance file.

  - `type: optional "claude_file_deleted"`

    Constant string confirming deletion

    default: claude_file_deleted

  - `claude_file_id: string`

    The ID of the file that was deleted

  - `id: string`

    **Deprecated**: Use `claude_file_id` instead; `id` always has the same value.

    Use `claude_file_id` instead; it has the same value.