---
title: Generated Files
url: https://platform.claude.com/docs/en/api/compliance/apps/chats/generated_files
---

# Generated Files

## Get Claude-generated file metadata

**GET** `/v1/compliance/apps/chats/generated-files/{claude_gen_file_id}`

Returns metadata for a file the assistant created via tool use.

Use the sibling `/content` endpoint to download the bytes.

### Path parameters

- `claude_gen_file_id: string`

  The generated-file id (e.g., 'claude_gen_file_abc123') as returned in `chat_messages[].generated_files[].id` from `GET /v1/compliance/apps/chats/{claude_chat_id}/messages`. Treat it as an opaque string; every id listed there is accepted.

### Headers

- `"anthropic-version": string`

  The version of the Claude API to use. Send an available version on every request. A request that sends any other value, including an empty one, returns a 400 error. This endpoint treats a request that omits this header as version `2023-06-01`; some other Compliance API endpoints return a 400 error instead.

  See [API versions](https://platform.claude.com/docs/en/api/versioning?sdk=http) for the available versions.

- `"x-api-key": optional string`

### Returns

- `id: string`

  Opaque generated-file id, e.g. 'claude_gen_file_abc123'.

- `claude_chat_id: string or null`

  The chat this generated file belongs to. When several chats use the file, one of them. Null when no chat is recorded for the file.

- `created_at: string or null`

  File creation timestamp, when available

  format: date-time

- `filename: string`

  Display name of the generated file

- `md5: string or null`

  Lowercase hex MD5 of the stored file. Null when no stored hash is available. The sibling `/content` endpoint also sets a `Content-MD5` header (base64 per RFC 1864) computed over the exact served bytes.

- `mime_type: string or null`

  MIME type of the stored file, when available

- `size_bytes: number or null`

  Size in bytes of the stored file, when available

### Example

```bash
curl https://api.anthropic.com/v1/compliance/apps/chats/generated-files/$CLAUDE_GEN_FILE_ID \
    -H 'anthropic-version: 2026-10-21' \
    -H "Authorization: Bearer $ANTHROPIC_COMPLIANCE_API_KEY"
```

#### Response (200)

```json
{
  "id": "id",
  "claude_chat_id": "claude_chat_id",
  "created_at": "2019-12-27T18:11:19.117Z",
  "filename": "filename",
  "md5": "md5",
  "mime_type": "mime_type",
  "size_bytes": 0
}
```

## Download a Claude-generated file

**GET** `/v1/compliance/apps/chats/generated-files/{claude_gen_file_id}/content`

Downloads the binary content of a file the assistant created via tool use.

### Path parameters

- `claude_gen_file_id: string`

  The generated-file id (e.g., 'claude_gen_file_abc123') as returned in `chat_messages[].generated_files[].id` from `GET /v1/compliance/apps/chats/{claude_chat_id}/messages`. Treat it as an opaque string; every id listed there is accepted.

### Headers

- `"anthropic-version": string`

  The version of the Claude API to use. Send an available version on every request. A request that sends any other value, including an empty one, returns a 400 error. This endpoint treats a request that omits this header as version `2023-06-01`; some other Compliance API endpoints return a 400 error instead.

  See [API versions](https://platform.claude.com/docs/en/api/versioning?sdk=http) for the available versions.

- `"x-api-key": optional string`

### Example

```bash
curl https://api.anthropic.com/v1/compliance/apps/chats/generated-files/$CLAUDE_GEN_FILE_ID/content \
    -H 'anthropic-version: 2026-10-21' \
    -H "Authorization: Bearer $ANTHROPIC_COMPLIANCE_API_KEY"
```

## Domain types

### Generated File Retrieve Response

- `GeneratedFileRetrieveResponse object`

  Metadata for GET /v1/compliance/apps/chats/generated-files/{claude_gen_file_id}.

  Returns metadata only. Use the sibling `/content` endpoint to download
  the bytes. To find the message that produced the file, when
  `claude_chat_id` is set, fetch
  `/v1/compliance/apps/chats/{claude_chat_id}/messages` and match on
  `generated_files[].id`.

  - `id: string`

    Opaque generated-file id, e.g. 'claude_gen_file_abc123'.

  - `claude_chat_id: string or null`

    The chat this generated file belongs to. When several chats use the file, one of them. Null when no chat is recorded for the file.

  - `created_at: string or null`

    File creation timestamp, when available

    format: date-time

  - `filename: string`

    Display name of the generated file

  - `md5: string or null`

    Lowercase hex MD5 of the stored file. Null when no stored hash is available. The sibling `/content` endpoint also sets a `Content-MD5` header (base64 per RFC 1864) computed over the exact served bytes.

  - `mime_type: string or null`

    MIME type of the stored file, when available

  - `size_bytes: number or null`

    Size in bytes of the stored file, when available