---
title: Get an organization's security posture
url: https://platform.claude.com/docs/en/api/compliance/organizations/security_posture/retrieve
---

# Get an organization's security posture

**GET** `/v1/compliance/organizations/{organization_id}/security_posture`

Get an organization's security controls and their current results.

Returns the organization's security controls, evaluated at the time of the
request, each with its attestation when this endpoint returns one. The controls come
in one `controls` list, which is not paginated. A control can have no entry, for
example when it is about a feature that the organization cannot have, so a missing
control is not a pass.

The `anthropic-version` header is required: a request without it, or with a value
that is not an available version, returns 400.
The endpoint takes no query parameters, so there is no filter, and a request with
any query parameter also returns 400. A request also returns 400 when the Compliance
API is not enabled for the API key's parent organization.
The request returns 404 when `organization_id` names no organization, names one
that the API key cannot read, or names one whose security controls are not
available. A request over a rate limit returns 429.

One error has an `error_code` in `error.details`. A 503 with
`posture_evaluation_failed` means that the evaluation could not be completed.
Wait for the time in the `Retry-After` header before trying again. A 504 means
that the evaluation did not finish in time, and the request can be tried again.

## Path parameters

- `organization_id: string`

  The organization's UUID

## Headers

- `"anthropic-version": string`

  The version of the Claude API to use. A request that omits this header, or sends a value that is not an available version, returns a 400 error.

  See [API versions](https://platform.claude.com/docs/en/api/versioning?sdk=http) for the available versions.

- `"x-api-key": optional string`

## Returns

- `type: "security_posture"`

  Always `security_posture`.

- `comments_status: "available" or "not_enabled" or "not_permitted" or 2 more`

  Whether attestation comments were read. More values can be added; read an unknown one as `unavailable`.

  - `"available"`

    Comments were read, so a null `comment` means that there is none, or that the attestation was saved moments ago.

  - `"not_enabled"`

    This endpoint does not return comments for the organization, so every `comment` is null.

  - `"not_permitted"`

    The API key holds neither `read:compliance_user_data` nor `read:org_audit`, so every `comment` and every `attested_by` is null.

  - `"requires_organization_key"`

    The API key was not created in the organization, for example because it was created for the parent organization, so no comment is read and every `comment` is null. `attested_by` is returned as it is to a key created in the organization. This value does not say whether this endpoint returns comments for the organization. Retrying does not help: only a key created in the organization can read its comments.

  - `"unavailable"`

    Comments could not be read for this response. A later request may succeed, but some causes persist, for example when the organization's customer-managed encryption key cannot be used.

- `controls: array of object`

  The organization's controls, never empty. A control can have no entry, for example when it is about a feature that the organization cannot have, so a missing control is not a pass.

  - `id: string`

    The control's identifier, which is the same for every organization and never changes.

  - `attestation: object or null`

    The attestation of this control. It is still returned after it stops being in effect; see its `state`. Null when nobody has attested, when attestations of this kind are not enabled for the organization, and while the status is `descriptive`, `not_applicable` or `not_evaluated`. It is also null when the attestation stored for the control is of a kind that this endpoint does not return, so null does not prove that nobody has attested.

    - `attested_at: string`

      When the attestation was made.

      format: date-time

    - `attested_by: object or null`

      Who made the attestation. Null when the response's `comments_status` is `not_permitted`, when showing who attested is not enabled for the organization, when the person's account has been deleted, or while Anthropic holds back who attested for every organization.

      - `type: "user_actor"`

        Always `user_actor`.

      - `user_id: string`

        User identifier (tagged ID, prefixed `user_`).

    - `comment: string or null`

      The comment saved with the attestation, of at most 2,000 characters. It is the text of the last save, which can keep words that an earlier administrator wrote. Null if there is none, or if the response's `comments_status` is not `available`.

    - `state: "check_passing" or "in_force" or "review_due" or "setting_changed" or null`

      Whether the attestation is still in effect. The API does not send null. More values can be added; read an unknown one as not in effect.

      - `"check_passing"`

        Not in effect: the automatic check passes.

      - `"in_force"`

        The attestation is in effect.

      - `"review_due"`

        Not in effect: the attestation's end date, also called its review date, has come, so it is due for review.

      - `"setting_changed"`

        Not in effect: the automatic check fails, either on a different value from the one whose risk was accepted, or after the accepted risk was recorded as ended.

  - `current_value: string or null`

    The value read for the control, as display text whose wording can change. It is in English, apart from values taken from the organization's settings, such as its allowed email domains. A list names only the entries that this endpoint recognizes, followed by the number of other entries, if any. Null on a manual control, while the status is `not_evaluated`, and while the status is `not_applicable` because the control applies only when another setting has a certain value.

  - `desired_state: string or null`

    The recommended value, as display text whose wording can change. It is in English, apart from values such as the organization's ID. Null when there is none for this organization.

  - `display_name: string`

    The control's display name, in English.

  - `rating: "descriptive" or "failed" or "not_attested" or "passed"`

    The control's overall result, which follows from `status`. More values can be added; read an unknown one as not passed.

    - `"descriptive"`

      Descriptive: not rated, which includes controls that do not apply or could not be read.

    - `"failed"`

      Failed. Because of an attestation that this endpoint does not return, a control can have this rating while the Security posture page shows it as Passed.

    - `"not_attested"`

      Not attested: a manual control with no attestation in effect.

    - `"passed"`

      Passed. This includes a control with an accepted risk in effect, whether automatic or manual.

  - `section: "capabilities" or "chats_desktop_mdm" or "claude_code_admin_console" or 7 more`

    The section that this control belongs to. More values can be added; treat an unknown one as a section of its own.

    - `"capabilities"`

      Capabilities

    - `"chats_desktop_mdm"`

      Chats: desktop device management

    - `"claude_code_admin_console"`

      Claude Code: admin console

    - `"claude_code_managed_settings"`

      Claude Code: managed settings

    - `"connectors_integrations"`

      Connectors and integrations

    - `"cowork_admin_console"`

      Cowork: admin console

    - `"cowork_desktop_mdm"`

      Cowork: desktop device management

    - `"data_privacy"`

      Data and privacy

    - `"healthy_adoption"`

      Healthy adoption

    - `"identity_access"`

      Identity and access

  - `setting_name: string or null`

    The `name` of the entry in the organization's effective settings that this control reads. Null when it reads no such entry.

  - `status: "attestation_not_enabled" or "attested_accepted_risk" or "attested_completed" or 10 more`

    Why the control has its rating. A manual control is one that only a person can check. An automatic control reads a value from the organization, usually one of its settings, and some are checked against a recommended value. The recommended values are those of the standard profile, which every organization is rated under. More values can be added; count a control with an unknown one by its `rating`.

    - `"attestation_not_enabled"`

      A manual control that nobody in the organization can attest to.

    - `"attested_accepted_risk"`

      A manual control attested as Accepted risk, with the attestation in effect.

    - `"attested_completed"`

      A manual control attested as Completed, with the attestation in effect.

    - `"descriptive"`

      The control is reported for information only.

    - `"exceeds_baseline"`

      The current value is stricter than the recommended value.

    - `"failed"`

      The current value does not meet the recommended value. An attestation that this endpoint does not return can also give a control this status.

    - `"failed_check_accepted_risk"`

      The automatic check fails, and an accepted risk is in effect.

    - `"matches_profile"`

      The current value equals the recommended value.

    - `"not_applicable"`

      The control does not apply to the organization.

    - `"not_attested"`

      A manual control that can be attested to, with no attestation in effect.

    - `"not_evaluated"`

      The setting behind the control, or another setting that decides whether the control applies, could not be read.

    - `"passed"`

      The current value meets the recommended value.

    - `"review"`

      The current value is looser than the recommended value.

- `evaluated_at: string`

  The time at which every control was evaluated.

  format: date-time

- `organization_id: string`

  The organization's UUID.

## Example

```bash
curl https://api.anthropic.com/v1/compliance/organizations/$ORGANIZATION_ID/security_posture \
    -H 'anthropic-version: 2026-10-21' \
    -H "Authorization: Bearer $ANTHROPIC_COMPLIANCE_API_KEY"
```

### Response (200)

```json
{
  "comments_status": "not_enabled",
  "controls": [
    {
      "id": "sso_enabled",
      "attestation": {
        "attested_at": "2025-03-12T18:22:41.123456Z",
        "attested_by": {
          "type": "user_actor",
          "user_id": "user_01WxYzAbCdEfGhJkMnPqRsTu"
        },
        "comment": null,
        "state": "in_force"
      },
      "current_value": "On",
      "desired_state": "On",
      "display_name": "Single sign-on (SSO)",
      "rating": "passed",
      "section": "identity_access",
      "setting_name": "sso_enabled",
      "status": "passed"
    }
  ],
  "evaluated_at": "2025-03-12T18:22:41.123456Z",
  "organization_id": "a1b2c3d4-e5f6-4789-a012-3456789abcde",
  "type": "security_posture"
}
```