---
title: Get artifact metadata
url: https://platform.claude.com/docs/en/api/compliance/apps/artifacts/retrieve
---

# Get artifact metadata

**GET** `/v1/compliance/apps/artifacts/{artifact_version_id}`

Returns metadata for an artifact version, without the content body.

Use the sibling `/content` endpoint to fetch the artifact text. The
`md5` and `size_bytes` fields here are computed over the UTF-8
encoding of that text, so a DLP consumer can dedupe or match hashes
without downloading every artifact.

## Path parameters

- `artifact_version_id: string`

  The artifact version ID (tagged ID, e.g., claude_artifact_version_abc123)

## Headers

- `"anthropic-version": string`

  The version of the Claude API to use. Send an available version on every request. A request that sends any other value, including an empty one, returns a 400 error. This endpoint treats a request that omits this header as version `2023-06-01`; some other Compliance API endpoints return a 400 error instead.

  See [API versions](https://platform.claude.com/docs/en/api/versioning?sdk=http) for the available versions.

- `"x-api-key": optional string`

## Returns

- `id: string`

  Artifact ID e.g. 'claude_artifact_abc123'

- `artifact_type: string or null`

  MIME-like artifact type e.g. 'application/vnd.ant.code'

- `claude_chat_id: string`

  The chat this artifact belongs to

- `created_at: string`

  Artifact version creation timestamp

  format: date-time

- `md5: string`

  Lowercase hex MD5 of the artifact content (UTF-8 encoded). Matches the `content` field returned by the sibling `/content` endpoint.

- `size_bytes: number`

  Size in bytes of the artifact content (UTF-8 encoded)

- `title: string or null`

  Artifact title

- `version_id: string`

  Artifact version ID e.g. 'claude_artifact_version_abc123'

## Example

```bash
curl https://api.anthropic.com/v1/compliance/apps/artifacts/$ARTIFACT_VERSION_ID \
    -H 'anthropic-version: 2026-10-21' \
    -H "Authorization: Bearer $ANTHROPIC_COMPLIANCE_API_KEY"
```

### Response (200)

```json
{
  "id": "id",
  "artifact_type": "artifact_type",
  "claude_chat_id": "claude_chat_id",
  "created_at": "2019-12-27T18:11:19.117Z",
  "md5": "md5",
  "size_bytes": 0,
  "title": "title",
  "version_id": "version_id"
}
```