---
title: Get chat messages
url: https://platform.claude.com/docs/en/api/compliance/apps/chats/messages/list
---

# Get chat messages

**GET** `/v1/compliance/apps/chats/{claude_chat_id}/messages`

Retrieves message history and file metadata for a specific chat.

## Path parameters

- `claude_chat_id: string`

  The chat ID (tagged ID, e.g., claude_chat_abc123)

## Query parameters

- `after_id: optional string`

  Pagination cursor for retrieving the next page of results. To paginate, pass the `last_id` value from the most recent response. Clients should treat this value as an opaque string and not attempt to parse or interpret its contents, as the format may change without notice.

- `before_id: optional string`

  Pagination cursor for retrieving the previous page of results. To paginate, pass the `first_id` value from the most recent response. Clients should treat this value as an opaque string and not attempt to parse or interpret its contents, as the format may change without notice.

- `created_at: optional object`

  - `gt: optional string`

    Filter messages created after this time (RFC 3339 format)

    format: date-time

  - `gte: optional string`

    Filter messages created at or after this time (RFC 3339 format)

    format: date-time

  - `lt: optional string`

    Filter messages created before this time (RFC 3339 format)

    format: date-time

  - `lte: optional string`

    Filter messages created at or before this time (RFC 3339 format)

    format: date-time

- `limit: optional number`

  Maximum results (max: 1000). When omitted, the full result set is returned in one response.

  minimum: 1, maximum: 1000

- `order: optional "asc" or "desc"`

  Sort direction for messages within the response. `asc` (the default) returns oldest-first; `desc` returns newest-first.

  default: asc

  - `"asc"`

  - `"desc"`

- `tool_result_max_chars: optional number`

  Maximum characters returned per tool-result text item. Items longer than this are shortened and the block's `truncated` field is set. Pass -1 to disable the limit.

  default: 10000, minimum: -1

- `tool_use_input_max_chars: optional number`

  Maximum characters of JSON-encoded tool input returned per tool_use block. Inputs longer than this are shortened and the block's `truncated` field is set. Pass -1 to disable the limit.

  default: 10000, minimum: -1

- `updated_at: optional object`

  - `gt: optional string`

    Filter messages updated after this time (RFC 3339 format)

    format: date-time

  - `gte: optional string`

    Filter messages updated at or after this time (RFC 3339 format)

    format: date-time

  - `lt: optional string`

    Filter messages updated before this time (RFC 3339 format)

    format: date-time

  - `lte: optional string`

    Filter messages updated at or before this time (RFC 3339 format)

    format: date-time

## Headers

- `"anthropic-version": string`

  The version of the Claude API to use. Send an available version on every request. A request that sends any other value, including an empty one, returns a 400 error. This endpoint treats a request that omits this header as version `2023-06-01`; some other Compliance API endpoints return a 400 error instead.

  See [API versions](https://platform.claude.com/docs/en/api/versioning?sdk=http) for the available versions.

- `"x-api-key": optional string`

## Returns

- `id: string`

  Chat ID

- `chat_messages: array of object`

  Array of chat messages in order of created_at

  - `id: string`

    Unique identifier for the message e.g. 'claude_chat_msg_abcd1234'

  - `artifacts: array of object or null`

    Versioned documents generated or updated by the assistant in this message. Download via `GET /v1/compliance/apps/artifacts/{artifact_version_id}/content`.

    - `id: string`

      Artifact ID e.g. 'claude_artifact_abc123'

    - `artifact_type: string or null`

      MIME-like artifact type e.g. 'application/vnd.ant.code'

    - `title: string or null`

      Artifact title

    - `version_id: string`

      Artifact version ID e.g. 'claude_artifact_version_abc123'

  - `content: array of Text or ToolUse or ToolResult`

    Content blocks within the message

    - `Text object`

      Text content block.

      - `type: "text"`

        default: text

      - `added_as_context: boolean`

        True when this text block was added to a human message as context for the assistant: the user did not type it in the message box. The wording of the app's own notes for the assistant is not exported: such a block has an empty `text`. Other added text is exported and can include content that the user or their app chose. False does not mean that the user typed the text. Always false on the last text block of a message, on assistant messages, and on messages sent before 2026-10-09, whose notes are exported in full.

        default: false

      - `text: string`

        Text content from human or assistant

      - `thinking_redacted: boolean`

        True when content enclosed in the assistant's internal-reasoning tags (or the tag markup itself) was removed from `text` during export. Removal never occurs with this field false. Always false on human messages.

        default: false

      - `truncated: boolean`

        True when `text` was shortened by the server's fixed per-string bound (1 MiB). Always false on chat text blocks.

        default: false

    - `ToolUse object`

      Tool invocation requested by the assistant.

      - `type: "tool_use"`

        default: tool_use

      - `id: string or null`

        Tool-use ID, e.g. 'toolu_01AbC...'

      - `input: string`

        Arguments passed to the tool, as a JSON-encoded string. May be shortened — see the `truncated` field

      - `integration_name: string or null`

        Name of the integration that provides this tool, when applicable

      - `mcp_server_url: string or null`

        Base URL (scheme, host, and path only) of the MCP server that provides this tool, when applicable

      - `name: string`

        Name of the tool invoked

      - `truncated: boolean`

        True when `input` was shortened. Pass the endpoint's tool-use input max parameter as -1 to request full content, subject to any server-side maximum the endpoint enforces.

        default: false

    - `ToolResult object`

      Result returned by a tool invocation.

      - `type: "tool_result"`

        default: tool_result

      - `content: array of object`

        Text content returned by the tool. Generated files are surfaced via the message's `generated_files` list; other non-text item types (including images and links) are omitted.

        - `type: "text"`

          default: text

        - `text: string`

          Text returned by the tool

      - `integration_name: string or null`

        Name of the integration that provides this tool, when applicable

      - `is_error: boolean`

        True when the tool reported an error

      - `mcp_server_url: string or null`

        Base URL (scheme, host, and path only) of the MCP server that provides this tool, when applicable

      - `name: string`

        Name of the tool that produced this result

      - `tool_use_id: string or null`

        ID of the tool_use block this result responds to

      - `truncated: boolean`

        True when one or more text items in `content` were shortened. Pass the endpoint's tool-result max parameter as -1 to request full content, subject to any server-side maximum the endpoint enforces.

        default: false

  - `created_at: string`

    Message creation timestamp - For human: when they sent the message, For assistant: when it completed the last content block

    format: date-time

  - `files: array of object or null`

    Binary file attachments uploaded by the user. Download via `GET /v1/compliance/apps/chats/files/{claude_file_id}/content`.

    - `id: string`

      File ID

    - `created_at: string`

      File creation timestamp

      format: date-time

    - `filename: string`

      Display name of the file

    - `md5: string or null`

      Lowercase hex MD5 of the file's preferred downloadable variant, as recorded at upload time. Null when no stored hash is available.

    - `mime_type: string or null`

      MIME type of the file's preferred downloadable variant (e.g. 'application/pdf')

    - `purview_sensitivity_labels: Found or NotApplicable or Unreadable or NotChecked or null`

      The Microsoft Purview sensitivity labels that the file had when it was uploaded. Null when no answer is available, for example because Anthropic had not enabled this field for the organization when the file was uploaded, and always for a project file. Only `found` with an empty `labels` means that the file had no label. `found` alone does not mean that the file had one, so a rule that looks for labeled files must test the entries of `labels` and not only `type`. Treat a `type` that you do not recognize as an answer that is not known. The values come from unsigned text inside the file, so they are a signal to alert on and not proof of how the file is classified.

      - `Found object`

        The file's labels were read. If `labels` is empty, every place where a file of this type can store a label was read, and the file has no label other than ones marked disabled or removed.

        - `type: optional "found"`

          default: found

        - `labels: optional array of object`

          The labels that the file applies, in no particular order: at most 16, and no two with the same `label_id` and `entra_tenant_id`. If there is at least one, others may exist, because part of the file could not be read, the file names more than 16, or an ID in it is not a GUID.

          - `label_id: string`

            ID of the label in Microsoft Purview, a lowercase GUID.

          - `entra_tenant_id: optional string or null`

            Directory (tenant) ID of the Microsoft Entra tenant that the label belongs to, a lowercase GUID. Null or absent when the file does not name exactly one tenant for the label, or names something that is not a GUID.

          - `has_protection: optional boolean or null`

            Whether the file says that the label encrypts it. Null or absent when the file does not say.

          - `label_name: optional string or null`

            The name that the file gives the label, at most 256 characters. Returned only in file metadata and on the files of chat messages, not in the Activity Feed. It can differ from the label's display name in Microsoft Purview, so use `label_id` to look that up. Null or absent when no name was recorded, for example because the file stores no usable name or was uploaded before Anthropic began recording names.

          - `set_at: optional string or null`

            When the file says the label was applied, in UTC and whole seconds. Null or absent when it gives no time that can be read.

            format: date-time

      - `NotApplicable object`

        Labels are not read from files of this type, whether or not such a file could hold one.

        - `type: optional "not_applicable"`

          default: not_applicable

      - `Unreadable object`

        No label could be read because of the file itself, for example because it is damaged or in an older Office format such as .doc.

        - `type: optional "unreadable"`

          default: unreadable

      - `NotChecked object`

        The read was not made or not completed for a reason that has nothing to do with the file's content, such as a timeout.

        - `type: optional "not_checked"`

          default: not_checked

    - `size_bytes: number or null`

      Size in bytes of the file's preferred downloadable variant, if known. Null for older files uploaded before size was recorded.

  - `generated_files: array of object or null`

    Downloadable files the assistant created via tool use (e.g. PDF, spreadsheet, slide deck). Distinct from `files`, which are uploads attached to the message. Download via `GET /v1/compliance/apps/chats/generated-files/{claude_gen_file_id}/content`.

    - `id: string`

      Generated-file id, e.g. 'claude_gen_file_abc123'. Treat the whole id as an opaque string; the encoding may change without notice.

    - `filename: string`

      Display name of the generated file

    - `md5: string or null`

      Lowercase hex MD5 of the generated file, when available. Null when no stored hash is available.

    - `mime_type: string or null`

      MIME type of the file, when known

    - `size_bytes: number or null`

      Size in bytes of the generated file, when available. Null when the file has expired or size is not recorded.

  - `role: "assistant" or "user"`

    Message sender (user or assistant)

    - `"assistant"`

    - `"user"`

- `created_at: string`

  Creation timestamp

  format: date-time

- `deleted_at: string or null`

  Deletion timestamp if deleted

  format: date-time

- `first_id: string or null`

  Opaque pagination cursor for the first message in the current result set. Pass as `before_id` on the next request to page backwards. Clients should treat this value as an opaque string and not attempt to parse or interpret its contents, as the format may change without notice.

- `has_more: boolean`

  Whether more chat messages exist beyond the current result set. Use `last_id` as `after_id` in a follow-up request to page forward.

  default: false

- `href: string`

  URL to view this chat in claude.ai

- `last_id: string or null`

  Opaque pagination cursor for the last message in the current result set. Pass as `after_id` on the next request to page forwards. Clients should treat this value as an opaque string and not attempt to parse or interpret its contents, as the format may change without notice.

- `model: string or null`

  Model selected for this chat (e.g. 'claude-opus-5'). May be null for legacy chats that never had a model recorded.

- `name: string`

  Chat name. Empty when `deleted_at` is set.

- `organization_uuid: string`

  Organization UUID this chat belongs to

- `project_id: string or null`

  Project ID this chat belongs to

- `tags: map[string]`

  The tags set on the chat itself, as each tag key's text mapped to its value's text. A project's tags aren't included. Empty when the chat has no tags, when `deleted_at` is set, while the chat is in a project, or when its tags aren't served, so empty doesn't always mean that the chat has none.

- `updated_at: string`

  Last update timestamp. Updated when the chat receives a new message, is moved into or out of a project, or is deleted in claude.ai. Other edits, such as renaming the chat, are not guaranteed to change it.

  format: date-time

- `user: object or null`

  The user who created the chat. Null when the API key is restricted to one organization and the creator is no longer a member of it.

  - `id: string`

    User identifier

  - `email_address: string`

    User's email address

- `organization_id: string`

  **Deprecated**

  Organization ID this chat belongs to

## Example

```bash
curl https://api.anthropic.com/v1/compliance/apps/chats/$CLAUDE_CHAT_ID/messages \
    -H 'anthropic-version: 2026-10-21' \
    -H "Authorization: Bearer $ANTHROPIC_COMPLIANCE_API_KEY"
```

### Response (200)

```json
{
  "id": "claude_chat_abc123",
  "name": "Product Requirements Discussion",
  "created_at": "2025-06-07T08:09:10Z",
  "updated_at": "2025-06-07T08:10:05Z",
  "organization_id": "org_abc123",
  "organization_uuid": "abcdef01-2345-6789-abcd-ef0123456789",
  "project_id": "claude_proj_xyz789",
  "model": "claude-opus-5",
  "user": {
    "id": "user_xyz456",
    "email_address": "user@example.com"
  },
  "tags": {},
  "href": "https://claude.ai/chat/abcdef01-2345-6789-abcd-ef0123456789",
  "chat_messages": [
    {
      "id": "claude_chat_msg_abc123",
      "role": "user",
      "created_at": "2025-06-07T08:09:10Z",
      "content": [
        {
          "type": "text",
          "text": "Can you help me draft requirements for our new dashboard feature?",
          "truncated": false,
          "thinking_redacted": false,
          "added_as_context": false
        }
      ],
      "files": [
        {
          "id": "claude_file_xyz789",
          "filename": "dashboard_mockup_v1.pdf",
          "mime_type": "application/pdf",
          "size_bytes": 12345,
          "md5": "5d41402abc4b2a76b9719d911017c592",
          "created_at": "2025-06-07T08:09:10Z"
        }
      ]
    },
    {
      "id": "claude_chat_msg_def456",
      "role": "assistant",
      "created_at": "2025-06-07T08:09:11Z",
      "content": [
        {
          "type": "text",
          "text": "I'd be happy to help you draft requirements for your dashboard feature...",
          "truncated": false,
          "thinking_redacted": false,
          "added_as_context": false
        }
      ],
      "artifacts": [
        {
          "id": "claude_artifact_abc123",
          "version_id": "claude_artifact_version_xyz789",
          "title": "Dashboard Requirements Draft",
          "artifact_type": "text/markdown"
        }
      ]
    },
    {
      "id": "claude_chat_msg_ghi789",
      "role": "user",
      "created_at": "2025-06-07T08:10:00Z",
      "content": [
        {
          "type": "text",
          "text": "Are there any open support tickets about the dashboard?",
          "truncated": false,
          "thinking_redacted": false,
          "added_as_context": false
        }
      ]
    },
    {
      "id": "claude_chat_msg_jkl012",
      "role": "assistant",
      "created_at": "2025-06-07T08:10:05Z",
      "content": [
        {
          "type": "tool_use",
          "id": "toolu_01Abc",
          "name": "search_tickets",
          "input": "{\"query\":\"dashboard\",\"status\":\"open\"}",
          "truncated": false,
          "integration_name": "Example Integration",
          "mcp_server_url": "https://mcp.example.com"
        },
        {
          "type": "tool_result",
          "tool_use_id": "toolu_01Abc",
          "name": "search_tickets",
          "is_error": false,
          "integration_name": "Example Integration",
          "mcp_server_url": "https://mcp.example.com",
          "content": [
            {
              "type": "text",
              "text": "2 open tickets: #1042 Dashboard loads slowly; #1057 Export button missing"
            }
          ],
          "truncated": false
        },
        {
          "type": "text",
          "text": "There are two open tickets: one about slow loading and one about a missing export button.",
          "truncated": false,
          "thinking_redacted": false,
          "added_as_context": false
        }
      ]
    }
  ],
  "has_more": false,
  "first_id": "eyJtc2dfdXVpZCI6ICIwZjcwYjA2Ni0uLi4ifQ==",
  "last_id": "eyJtc2dfdXVpZCI6ICI3YzFlOWQ0Yi0uLi4ifQ=="
}
```