---
title: Get Claude-generated file metadata
url: https://platform.claude.com/docs/en/api/compliance/apps/chats/generated_files/retrieve
---

# Get Claude-generated file metadata

**GET** `/v1/compliance/apps/chats/generated-files/{claude_gen_file_id}`

Returns metadata for a file the assistant created via tool use.

Use the sibling `/content` endpoint to download the bytes.

## Path parameters

- `claude_gen_file_id: string`

  The generated-file id (e.g., 'claude_gen_file_abc123') as returned in `chat_messages[].generated_files[].id` from `GET /v1/compliance/apps/chats/{claude_chat_id}/messages`. Treat it as an opaque string; every id listed there is accepted.

## Headers

- `"anthropic-version": string`

  The version of the Claude API to use. Send an available version on every request. A request that sends any other value, including an empty one, returns a 400 error. This endpoint treats a request that omits this header as version `2023-06-01`; some other Compliance API endpoints return a 400 error instead.

  See [API versions](https://platform.claude.com/docs/en/api/versioning?sdk=http) for the available versions.

- `"x-api-key": optional string`

## Returns

- `id: string`

  Opaque generated-file id, e.g. 'claude_gen_file_abc123'.

- `claude_chat_id: string or null`

  The chat this generated file belongs to. When several chats use the file, one of them. Null when no chat is recorded for the file.

- `created_at: string or null`

  File creation timestamp, when available

  format: date-time

- `filename: string`

  Display name of the generated file

- `md5: string or null`

  Lowercase hex MD5 of the stored file. Null when no stored hash is available. The sibling `/content` endpoint also sets a `Content-MD5` header (base64 per RFC 1864) computed over the exact served bytes.

- `mime_type: string or null`

  MIME type of the stored file, when available

- `size_bytes: number or null`

  Size in bytes of the stored file, when available

## Example

```bash
curl https://api.anthropic.com/v1/compliance/apps/chats/generated-files/$CLAUDE_GEN_FILE_ID \
    -H 'anthropic-version: 2026-10-21' \
    -H "Authorization: Bearer $ANTHROPIC_COMPLIANCE_API_KEY"
```

### Response (200)

```json
{
  "id": "id",
  "claude_chat_id": "claude_chat_id",
  "created_at": "2019-12-27T18:11:19.117Z",
  "filename": "filename",
  "md5": "md5",
  "mime_type": "mime_type",
  "size_bytes": 0
}
```