---
title: Get Compliance Group
url: https://platform.claude.com/docs/en/api/compliance/groups/retrieve
---

# Get Compliance Group

**GET** `/v1/compliance/groups/{group_id}`

Get Compliance Group

## Path parameters

- `group_id: string`

  The group ID (tagged ID, e.g., rbac_group_abc123)

## Headers

- `"anthropic-version": string`

  The version of the Claude API to use. Send an available version on every request. A request that sends any other value, including an empty one, returns a 400 error. This endpoint treats a request that omits this header as version `2023-06-01`; some other Compliance API endpoints return a 400 error instead.

  See [API versions](https://platform.claude.com/docs/en/api/versioning?sdk=http) for the available versions.

- `"x-api-key": optional string`

## Returns

- `id: string`

  Group identifier (tagged ID)

- `created_at: string or null`

  Group creation timestamp (RFC 3339)

  format: date-time

- `description: string`

  Group description

- `name: string`

  Group name

- `roles: array of string or null`

  Role IDs assigned to this group.

- `source_type: string`

  How the group was created ('direct' or 'scim')

- `updated_at: string or null`

  Group last-updated timestamp (RFC 3339)

  format: date-time

## Example

```bash
curl https://api.anthropic.com/v1/compliance/groups/$GROUP_ID \
    -H 'anthropic-version: 2026-10-21' \
    -H "Authorization: Bearer $ANTHROPIC_COMPLIANCE_API_KEY"
```

### Response (200)

```json
{
  "id": "rbac_group_012rppKaSVsmTo6NqRDXQXNF",
  "created_at": "2025-03-12T18:22:41.123456Z",
  "description": "All members of the engineering organization",
  "name": "Engineering Team",
  "roles": [
    "rbac_role_01SGBg3kEnZrdsVR2QmyJbvD",
    "rbac_role_01HtCd4mFoAseWS3RnzKcwE7"
  ],
  "source_type": "scim",
  "updated_at": "2025-03-14T09:05:17.456789Z"
}
```