---
title: Get Compliance Role
url: https://platform.claude.com/docs/en/api/compliance/organizations/roles/retrieve
---

# Get Compliance Role

**GET** `/v1/compliance/organizations/{org_uuid}/roles/{role_id}`

Get Compliance Role

## Path parameters

- `org_uuid: string`

  The organization UUID

- `role_id: string`

  The role ID (tagged ID, e.g., rbac_role_abc123)

## Headers

- `"anthropic-version": string`

  The version of the Claude API to use. Send an available version on every request. A request that sends any other value, including an empty one, returns a 400 error. This endpoint treats a request that omits this header as version `2023-06-01`; some other Compliance API endpoints return a 400 error instead.

  See [API versions](https://platform.claude.com/docs/en/api/versioning?sdk=http) for the available versions.

- `"x-api-key": optional string`

## Returns

- `id: string`

  Role identifier (tagged ID)

- `created_at: string or null`

  Role creation timestamp (RFC 3339)

  format: date-time

- `description: string`

  Role description

- `name: string`

  Role name

- `updated_at: string or null`

  Role last-updated timestamp (RFC 3339)

  format: date-time

## Example

```bash
curl https://api.anthropic.com/v1/compliance/organizations/$ORG_UUID/roles/$ROLE_ID \
    -H 'anthropic-version: 2026-10-21' \
    -H "Authorization: Bearer $ANTHROPIC_COMPLIANCE_API_KEY"
```

### Response (200)

```json
{
  "id": "rbac_role_01SGBg3kEnZrdsVR2QmyJbvD",
  "created_at": "2025-03-12T18:22:41.123456Z",
  "description": "Full administrative access to organization settings and members",
  "name": "Organization Admin",
  "updated_at": "2025-03-14T09:05:17.456789Z"
}
```