---
title: Get effective organization settings
url: https://platform.claude.com/docs/en/api/compliance/organizations/settings/retrieve
---

# Get effective organization settings

**GET** `/v1/compliance/organizations/{organization_id}/settings`

Retrieve the effective settings for an organization.

Returns the settings currently in force for the given organization — the
enforced state after all policies are applied, which may differ from what
is configured in the admin console. Limits from a member's role are not
reflected. Settings an organization's
administrators cannot change (for example, ones controlled by Anthropic
policy or not available to the organization) are omitted from the list.
Settings that report a compliance arrangement with Anthropic are the
exception. The HIPAA compliance and Access Transparency settings are always
included. The API zero data retention setting is reported for Claude Console
organizations. The Claude Code zero data retention, customer-managed
encryption keys (CMEK) and US-only inference settings are reported for
Claude Enterprise organizations, as are the HIPAA configuration for Claude
Code and Cowork and the unified HIPAA configuration
(hipaa_full_configuration_enabled).
Each reports whether the arrangement is in place at the
organization level; a retention setting on an individual workspace is not
reflected.

The organization must belong to the API key's organization hierarchy;
unknown organizations and organizations outside the hierarchy return 404.
The verified_domains, identity_providers, organization_creation_blocked,
connector_domain_guard_enabled and centralized_management_enabled settings
describe the whole parent organization and are returned only to API keys
that are not restricted to a single organization. The
organization_creation_blocked and connector_domain_guard_enabled settings are
true only while the parent organization has a verified domain. The
compliance_api_logging_enabled setting reports whether compliance logging is
on for this organization, and is omitted on plans without the Compliance API.
The smart_reports_attribution_enabled setting can be omitted when the API key
was not created in the requested organization; its absence does not mean it is off.

## Path parameters

- `organization_id: string`

  The organization's UUID

## Headers

- `"anthropic-version": string`

  The version of the Claude API to use. Send an available version on every request. A request that sends any other value, including an empty one, returns a 400 error. This endpoint treats a request that omits this header as version `2023-06-01`; some other Compliance API endpoints return a 400 error instead.

  See [API versions](https://platform.claude.com/docs/en/api/versioning?sdk=http) for the available versions.

- `"x-api-key": optional string`

## Returns

- `type: optional "effective_organization_settings"`

  default: effective_organization_settings

- `api_keys: array of object`

  Compliance API keys configured for the organization hierarchy, ordered by creation time ascending. Key secret values are never included.

  - `type: optional "compliance_api_key"`

    default: compliance_api_key

  - `id: string`

    Unique identifier for the API key.

  - `created_at: string`

    When the key was created.

    format: date-time

  - `created_by_id: string or null`

    Identifier of the user who created the key, or null when the key was created by automation or its creator's account no longer exists.

  - `is_active: boolean`

    Whether the key is currently active. A deactivated key is listed for audit visibility but cannot authenticate requests.

  - `name: string`

    The name given to the API key when it was created.

  - `scopes: array of string`

    The permission scopes granted to the key.

  - `expires_at: optional string or null`

    When the key will stop authenticating, or null when the key does not expire.

    format: date-time

- `organization_id: string`

- `settings: array of Boolean or Integer or String or 11 more`

  - `Boolean object`

    A setting whose enforced value is a single true/false flag.

    The words in quotes after "Admin setting" are the setting's label in organization
    settings. Labels can change, and can differ between organizations.

    - `type: optional "boolean"`

      default: boolean

    - `name: "access_transparency_enabled" or "ai_powered_artifacts_enabled" or "analytics_api_enabled" or 134 more`

      - `"access_transparency_enabled"`

        Whether Access Transparency is on for the whole organization. When false, it can still be on for individual workspaces.

      - `"ai_powered_artifacts_enabled"`

        Whether artifacts can use Claude. Admin setting: "AI-powered artifacts".

      - `"analytics_api_enabled"`

        Whether the Analytics API is on. Admin setting: "Analytics API".

      - `"api_workbench_feedback_collection_enabled"`

        Whether members of a Claude Console organization can rate responses in the Workbench and share that feedback with Anthropic.

      - `"api_zero_data_retention_enabled"`

        Whether Anthropic has turned on zero data retention for the Claude Console organization. This value might not apply to workspaces that have their own retention setting.

      - `"artifact_app_full_access_enabled"`

        Whether artifacts installed as apps can ask members for full access to their computer.

      - `"artifact_app_permissions_enabled"`

        Whether artifacts installed as apps can ask members for permission to use desktop features, such as notifications and keyboard shortcuts.

      - `"artifact_connectors_enabled"`

        Whether artifacts can use connectors. Admin setting: "Enable artifact connectors".

      - `"artifact_external_sharing_enabled"`

        Whether members can share artifacts by public link. When false, an admin can still allow a public link for a single artifact. Admin setting: "External sharing".

      - `"artifact_install_as_app_enabled"`

        Whether members can install artifacts as apps in Claude Desktop.

      - `"artifact_motion_record_enabled"`

        Whether members can record their screen, camera, and microphone and add the recording to a Motion artifact. Admin setting: "Record in Motion".

      - `"artifact_organization_wide_sharing_enabled"`

        Whether members can share artifacts with the whole organization. Admin setting: "Organization-wide sharing".

      - `"artifact_outside_organization_invites_enabled"`

        Whether members can invite people outside the organization to an artifact by email. A separate setting controls invitations within the parent organization. Admin setting: "Email invitations outside your organization".

      - `"artifact_presence_enabled"`

        Whether people can see who is viewing an artifact. Admin setting: "Viewer activity".

      - `"artifact_publishing_enabled"`

        Whether members can create, edit, and share artifacts. When false, some existing artifacts and links still work. Admin setting: "Artifacts".

      - `"artifact_type_dashboards_enabled"`

        Whether members can create artifacts of Anthropic's built-in Data type, such as dashboards. Admin setting: "Data", under "Artifact types".

      - `"artifact_type_design_enabled"`

        Whether members can create artifacts of Anthropic's built-in Design type. For standalone Claude Design, see `claude_design_enabled`. Admin setting: "Design", under "Artifact types".

      - `"artifact_type_docs_enabled"`

        Whether members can create artifacts of Anthropic's built-in Docs type. Admin setting: "Docs", under "Artifact types".

      - `"artifact_type_motion_enabled"`

        Whether members can create artifacts of Anthropic's built-in Motion type. Admin setting: "Motion", under "Artifact types".

      - `"artifact_type_sheets_enabled"`

        Whether members can create artifacts of Anthropic's built-in Sheets type. Admin setting: "Sheets", under "Artifact types".

      - `"artifact_type_slides_enabled"`

        Whether members can create artifacts of Anthropic's built-in Slides type. Admin setting: "Slides", under "Artifact types".

      - `"artifact_type_whiteboard_enabled"`

        Whether members can create artifacts of Anthropic's built-in Whiteboard type. Admin setting: "Whiteboard", under "Artifact types".

      - `"ask_your_org_enabled"`

        Whether members can search across the organization's connected sources. Admin setting: "Ask your org", or the organization's own name for it.

      - `"browser_captcha_attempts_enabled"`

        Whether members can have Claude try to solve CAPTCHAs and other human verification challenges when it works in a browser.

      - `"browser_sign_in_code_lookup_enabled"`

        Whether members can have Claude find and use one-time sign-in codes when it works in a browser.

      - `"built_in_browser_data_import_enabled"`

        Whether members can import cookies and site data from other browsers into the built-in browser. Admin setting: "Import cookies from other browsers".

      - `"built_in_browser_enabled"`

        Whether Claude can use the built-in browser of the Claude desktop app to open websites. Admin setting: "Built-in browser".

      - `"centralized_management_enabled"`

        Whether the parent organization is enrolled in Centralized Management.

      - `"chat_cowork_unified_enabled"`

        Whether unified Chat and Cowork is on. Admin setting: "Chat and Cowork unified".

      - `"chat_enabled"`

        Whether members can use chat. This setting also controls whether they can use projects outside Cowork. Admin setting: "Chat".

      - `"claude_academy_inference_enabled"`

        Whether members can use Claude in Claude Academy. Admin setting: "Claude in Academy".

      - `"claude_ai_ccr_support_sharing_enabled"`

        Whether the Anthropic support access setting for Claude Code sessions is on.

      - `"claude_ai_chat_external_sharing_enabled"`

        Whether members can share chats with people outside the organization.

      - `"claude_ai_chat_org_sharing_enabled"`

        Whether members can share a chat with everyone in the organization, unless another restriction prevents it. Admin setting: "Share chats with everyone in your organization".

      - `"claude_ai_chat_sharing_enabled"`

        Whether members can share chats. Admin setting: "Share chats".

      - `"claude_ai_feedback_collection_enabled"`

        Whether members can rate Claude's responses and share that feedback with Anthropic. Admin setting: "Rate chats".

      - `"claude_ai_integration_sharing_enabled"`

        Whether members can share chats that use connectors. Admin setting: "Share chats that use connectors".

      - `"claude_ai_skill_plugins_scanning_enabled"`

        Whether skills and plugins are scanned for security concerns when they are uploaded. A member's own uploads are not scanned if their custom role does not include scanning.

      - `"claude_code_desktop_bypass_permissions_enabled"`

        A former admin setting for Claude Code's bypass permissions mode. False does not mean that the mode is blocked. To block it, set `permissions.disableBypassPermissionsMode` to `disable` in Claude Code's managed settings.

      - `"claude_code_desktop_enabled"`

        Whether members can use Claude Code in the Claude desktop app. Admin setting: "Desktop", for Claude Code.

      - `"claude_code_fast_mode_enabled"`

        Whether members can use fast mode in Claude Code. Admin setting: "Fast mode".

      - `"claude_code_managed_settings_group_based"`

        Whether groups of members have their own Claude Code managed settings, in place of one configuration for the organization.

      - `"claude_code_metrics_logging_enabled"`

        Whether Claude Code sends usage metrics for the organization's analytics. Admin setting: "Claude Code analytics".

      - `"claude_code_personal_environments_disabled"`

        Whether members are blocked from creating personal Anthropic-hosted environments for Claude Code and from starting cloud sessions or scheduled tasks in them. Admin setting: "Allow members to create personal environments". The value is true when that setting is off.

      - `"claude_code_remote_control_enabled"`

        Whether members can use claude.ai or the Claude mobile app to continue Claude Code sessions that run on their computer. Admin setting: "Remote Control".

      - `"claude_code_review_enabled"`

        Whether Claude can review the organization's pull requests through Code Review. When false, members can still start reviews from Claude Code. Admin setting: "Allow code review".

      - `"claude_code_review_tips_enabled"`

        Whether Claude adds tips about Code Review to pull requests. Admin setting: "Show tips on pull requests".

      - `"claude_code_routines_enabled"`

        Whether members can create scheduled and webhook-triggered tasks that run Claude Code in the cloud. Turning this setting off also turns off Cowork's scheduled tasks in the cloud. Claude Tag's scheduled tasks can still run. Admin setting: "Scheduled tasks".

      - `"claude_code_security_enabled"`

        Whether Claude Security is on. Admin setting: "Turn on for your organization", for Claude Security.

      - `"claude_code_trusted_devices_required"`

        Whether members must verify each new device before it can connect remotely to Claude on their computer. Admin setting: "Require trusted devices".

      - `"claude_code_web_enabled"`

        Whether members can use Claude Code in cloud sessions. Admin setting: "Cloud sessions".

      - `"claude_code_workflows_enabled"`

        Whether members can run dynamic workflows in Claude Code. Admin setting: "Dynamic workflows".

      - `"claude_data_certified_queries_enabled"`

        Whether the organization can certify Claude Data queries and artifacts as trusted. Before queries can be certified, an admin must also choose a plugin to store them. Claude can read the stored queries wherever that plugin is installed, even when this setting is false. Admin setting: "Certified queries", under "Data".

      - `"claude_data_live_sharing_enabled"`

        Whether an editor can let viewers in the organization run a Data artifact's queries with the editor's connector access. Those viewers can see the results without their own access to the data source. Access Transparency or organization-wide zero data retention might block this feature even when the setting is true. Admin setting: "Live sharing", under "Data".

      - `"claude_design_enabled"`

        Whether members can access the projects that they have in standalone Claude Design. For designs that are artifacts, see `artifact_type_design_enabled`. Admin setting: "Enable for your organization", for Claude Design.

      - `"claude_desktop_organization_required"`

        Whether members who also belong to another organization must switch to this one when they sign in to Claude Desktop. Device management or another organization's settings can prevent the switch. This setting does not stop people from signing in with another account. Admin setting: "Require this organization in Claude Desktop".

      - `"claude_enterprise_claude_code_zero_data_retention_enabled"`

        Whether zero data retention applies to Claude Code.

      - `"claude_for_apple_watch_enabled"`

        Whether members can use Claude for Apple Watch. Admin setting: "Claude for Apple Watch".

      - `"claude_in_chrome_enabled"`

        Whether members can use Claude in Chrome. Admin setting: "Claude in Chrome".

      - `"claude_in_slack_direct_messages_enabled"`

        Whether members can send direct messages to Claude Tag. Admin setting: "Allow direct messages", for Claude Tag.

      - `"claude_in_slack_enabled"`

        Whether members can use Claude Tag. Admin setting: "Claude Tag".

      - `"claude_in_slack_verified_domain_required"`

        Whether a member's Slack email address must be on a verified domain before they can connect Slack to their Claude account in this organization. Admin setting: "Restrict to your verified domains", for Claude Tag.

      - `"claude_science_auto_mode_enabled"`

        Whether members can use auto mode in the standalone Claude Science desktop app. In auto mode, Claude approves its own actions.

      - `"claude_science_custom_connectors_enabled"`

        Whether members can add custom connectors in the standalone Claude Science desktop app.

      - `"claude_science_custom_skills_enabled"`

        Whether members can add custom skills in the standalone Claude Science desktop app.

      - `"claude_science_enabled"`

        Whether the standalone Claude Science desktop app is on. Even when false, members might be able to use Claude Science in Claude.

      - `"claude_science_local_work_import_enabled"`

        Whether members can import Claude Science work into their account in the organization. This setting applies to work saved on their computer under another sign-in.

      - `"claude_science_managed_network_allowlist_enabled"`

        Whether the organization manages the network allowlist for the standalone Claude Science desktop app. If false, each member manages their own allowlist.

      - `"claude_science_memory_enabled"`

        Whether memory is on in the standalone Claude Science desktop app.

      - `"claude_science_modal_enabled"`

        Whether members can connect Modal cloud compute in the standalone Claude Science desktop app.

      - `"claude_science_scientific_model_endpoints_enabled"`

        Whether members can use scientific model endpoints in the standalone Claude Science desktop app.

      - `"claude_science_ssh_hosts_enabled"`

        Whether members can use SSH hosts with Claude Science.

      - `"cmek_enabled"`

        Whether the organization uses a customer-managed encryption key (CMEK). Admin setting: "Encryption keys".

      - `"code_execution_enabled"`

        Whether Claude can run code in the cloud and create files in chats. Cowork and Claude Code have their own settings. Admin setting: "Cloud code execution and file creation".

      - `"code_execution_network_egress_enabled"`

        Whether code that Claude runs in chats has network access. The value is false when code execution is off for chats, even if Cowork has network access. Admin setting: "Network access".

      - `"compliance_api_logging_enabled"`

        Whether the organization's activities are recorded for the Compliance API. Admin setting: "Compliance API".

      - `"computer_access_enabled"`

        Whether members can let Claude access their computer's files, apps, and browser from scheduled tasks, Claude on the web, or the Claude mobile apps. For Claude Code Remote Control, see `claude_code_remote_control_enabled`. Admin setting: "Computer access".

      - `"connector_domain_guard_enabled"`

        Whether only the enterprise's Claude accounts can connect a service by signing in to it with an email address on a verified domain. This restriction applies to supported connectors. Admin setting: "Restrict verified-domain connectors to your enterprise".

      - `"connector_file_downloads_enabled"`

        Whether members can get files from connectors.

      - `"connector_file_uploads_enabled"`

        Whether members can send files to connectors.

      - `"connector_requests_enabled"`

        Whether members can ask for connectors that the organization does not have. Admin setting: "Let members request connectors".

      - `"connector_tools_default_always_allow"`

        Whether members can choose "Always allow" for a connector tool. Even when false, connector tools can run without approval in some places, such as scheduled tasks. Some organizations do not have an admin switch for this setting. For Cowork and cloud sessions, see also `cowork_mcp_always_allow_enabled`.

      - `"content_redaction_enabled"`

        Whether content redaction applies to the organization. This does not mean that Claude removes sensitive data from conversations. Admins cannot change this setting directly. It depends on arrangements with Anthropic, such as the HIPAA configuration or organization-wide zero data retention.

      - `"cowork_act_without_asking_mode_enabled"`

        Whether members can let Claude act without asking for approval in Cowork. In unified Chat and Cowork, this setting applies to scheduled tasks and the built-in browser. Admin setting: "Allow 'Skip all approvals' mode".

      - `"cowork_auto_mode_enabled"`

        Whether members can let Claude approve its own actions after a safety check. This setting applies to Cowork and to unified Chat and Cowork. Admin setting: "Allow Auto mode".

      - `"cowork_enabled"`

        Whether members can use Cowork as a separate product. For unified Chat and Cowork, see `chat_cowork_unified_enabled`. Admin setting: "Enable for your organization", for Cowork.

      - `"cowork_live_artifacts_enabled"`

        Whether members can use and share Live Artifacts, which are pages that Cowork saves on a member's computer. Admin setting: "Live Artifacts in Cowork".

      - `"cowork_mcp_always_allow_enabled"`

        Whether members can choose "Always allow" for connector tools that can make changes. This setting applies to Cowork, cloud sessions, and unified Chat and Cowork. Even when false, scheduled tasks can run these tools without approval. Admin setting: "Allow 'Always allow' for connector tools".

      - `"cowork_otlp_export_configured"`

        Whether an OpenTelemetry endpoint is set for Cowork monitoring.

      - `"desktop_extension_allowlist_enabled"`

        Whether members can install only the desktop extensions on the organization's allowlist. Admin setting: "Desktop extension allowlist".

      - `"directory_sync_enabled"`

        Whether directory sync (SCIM) is on.

      - `"discoverability_enabled"`

        Whether people can find the organization by their email domain and either join or ask to join. `discoverable_domains` lists the eligible domains. Admin setting: "Discoverable", in the list of domains.

      - `"efficient_mode_enabled"`

        Whether efficient mode is on for unified Chat and Cowork.

      - `"email_updates_from_anthropic_enabled"`

        Whether the organization allows Anthropic to email its members about new features, tips, and offers. This setting does not apply to Owners and Primary Owners, or to other email, such as account notices and event invitations. The value does not reflect a member's own choice to unsubscribe. Admin setting: "Email updates from Anthropic".

      - `"frontier_data_use_enabled"`

        Whether the frontier services data use setting is on.

      - `"group_skill_sharing_enabled"`

        Whether members can share skills and plugins with groups.

      - `"hipaa_claude_code_cowork_restrictions_enabled"`

        Whether the HIPAA configuration also applies to Claude Code and Cowork in local mode.

      - `"hipaa_compliance_enabled"`

        Whether the organization has the HIPAA configuration. Admin setting: "HIPAA configuration".

      - `"hipaa_full_configuration_enabled"`

        Whether the HIPAA configuration also applies to unified Claude, Claude Code cloud sessions, and other cloud features. The value is false while zero data retention applies to Claude Code. Admin setting: "Unified HIPAA configuration".

      - `"inference_hooks_enabled"`

        Whether Inference hooks are allowed for the organization. To see whether prompts are inspected, check `inference_hooks_configuration`. Admin setting: "Allow for your organization", under "Inference hooks".

      - `"inline_visualizations_enabled"`

        Whether Claude can show interactive charts and diagrams in a conversation. Admin setting: "Inline visualizations".

      - `"invite_link_enabled"`

        Whether people can join with an invite link. Admin setting: "Invite link".

      - `"ip_allowlist_enabled"`

        Whether access is limited to the addresses in `ip_allowlist_ip_ranges`. Admin setting: "IP allowlist".

      - `"join_request_auto_approval_enabled"`

        Whether people can join without an admin's approval when a member invites them or when they find the organization. Admin setting: "New member approval".

      - `"location_metadata_enabled"`

        Whether Claude can use members' approximate location (city or region). Admin setting: "Location metadata".

      - `"managed_mobile_apps_enabled"`

        Whether the organization allows Claude for Intune. True does not mean that the app is set up. Admin setting: "Mobile app restriction".

      - `"member_invites_enabled"`

        Whether members can invite people by email. Admin setting: "Member invites".

      - `"member_usage_dashboard_visible"`

        Whether members can see their own spend by product, model, and skill. Admin setting: "Member analytics".

      - `"member_usage_ring_enabled"`

        Whether members see a ring in the chat and Cowork message box when they're close to their own usage or spend limit. The ring shows how much of that limit they've used. This setting doesn't apply to the mobile apps. Admin setting: "Usage ring in the message box".

      - `"memory_enabled"`

        Whether Claude remembers context from each member's own past chats. This setting does not apply to searching past chats. Admin setting: "Enable memory for your team".

      - `"office_agents_otlp_export_configured"`

        Whether an OpenTelemetry endpoint is set for Office agents monitoring.

      - `"org_wide_skill_sharing_enabled"`

        Whether members can share skills with the whole organization. If the response has `claude_ai_skill_publish_policy`, use that setting instead.

      - `"organization_creation_blocked"`

        Whether people with an email address on a verified domain are blocked from creating organizations, including personal accounts. Admin setting: "Restrict organization creation".

      - `"organization_instructions_configured"`

        Whether the organization has saved instructions for Claude that apply to every member. The response does not include the instructions. Admin setting: "Organization instructions".

      - `"product_feedback_enabled"`

        Whether the organization allows members to share product feedback with Anthropic and receive user research invitations. Even when true, feedback can be blocked for other reasons, such as a customer-managed encryption key. Admin setting: "Product feedback and research" in Claude Team and Enterprise, and "Product feedback" in the Claude Console. To see whether members can rate Claude's responses, check `claude_ai_feedback_collection_enabled`.

      - `"project_sharing_enabled"`

        Whether members can share projects. Admin setting: "Share projects".

      - `"public_mobile_apps_enabled"`

        Whether the organization allows Claude's mobile apps, such as Claude for iOS and Claude for Android. This value does not apply to Claude for Intune. Admin setting: "Mobile app restriction".

      - `"public_projects_enabled"`

        Whether members can share projects with everyone in the organization. Admin setting: "Public projects".

      - `"scim_welcome_email_enabled"`

        Whether members get a welcome email when directory sync adds them. Admin setting: "Send a welcome email to new members".

      - `"security_posture_page_enabled"`

        Whether the Security Center page in organization settings is on.

      - `"skill_sharing_enabled"`

        Whether members can share skills and plugins with specific people.

      - `"skills_enabled"`

        Whether members can use skills in Claude, and whether Claude Code can sync skills and plugins from Claude. When false, Claude Code can still use skills and plugins on a member's computer, and plugins can still work in some organizations.

      - `"skills_over_mcp_enabled"`

        Whether members can use the skills that connectors serve.

      - `"smart_reports_attribution_enabled"`

        Whether Smart Reports can show which member ran a session. Even when false, a name can appear in a report. The value can be true while Smart Reports are off, because it also applies to earlier reports. Admin setting: "Allow attribution to individual org members".

      - `"smart_reports_enabled"`

        Whether Smart Reports are on. These reports show how the organization uses Claude.

      - `"sso_claude_ai_enforced"`

        Whether single sign-on is required for Claude on every verified domain. Admin setting: "Require SSO for Claude".

      - `"sso_console_enforced"`

        Whether single sign-on is required for the Claude Console on every verified domain. Admin setting: "Require SSO for Console".

      - `"sso_enabled"`

        Whether single sign-on (SSO) is on. Admin setting: "Single sign-on (SSO)".

      - `"sso_seat_tier_assignment_enabled"`

        Whether members get their seat tier from their identity provider groups. Admin setting: "Assign seat tiers to IdP groups".

      - `"support_contact_always_include_admins_owners"`

        Whether admins and owners are automatically included among the members who can contact Anthropic's support team. Admin setting: "Always include admins and owners".

      - `"support_contacts_enabled"`

        Whether designated members can contact Anthropic's support team when the AI support agent cannot help. Admin setting: "Message the Anthropic team".

      - `"third_party_interactive_content_enabled"`

        Whether Claude can show maps, images, and other visual content from third-party services. Admin setting: "Interactive content".

      - `"us_only_inference_enabled"`

        Whether inference runs only in the United States. Admin setting: "US-only inference".

      - `"user_skill_creation_enabled"`

        Whether members can upload or create their own skills and plugins in Claude. This setting does not apply to Claude Code skills and plugins stored on a member's computer. Admin setting: "User-created skills".

      - `"voice_mode_enabled"`

        Whether the organization's setting for voice mode is on.

      - `"web_search_enabled"`

        Whether Claude can search the web in chat and Cowork. This setting does not apply to Claude Code. Admin setting: "Web search".

      - `"work_across_apps_enabled"`

        Whether Claude can share context between apps such as Excel and PowerPoint. Admin setting: "Let Claude work across apps".

    - `value: boolean`

  - `Integer object`

    A setting whose enforced value is a whole number; null means no limit
    or value is in force.

    - `type: optional "integer"`

      default: integer

    - `name: "account_session_duration_seconds" or "claude_code_managed_settings_version" or "claude_in_slack_session_retention_days" or "security_posture_comparison_window_days"`

      - `"account_session_duration_seconds"`

        The number of seconds after which members must sign in again. Admin setting: "Shortened session length".

      - `"claude_code_managed_settings_version"`

        The version number of the organization's Claude Code managed settings. The response does not include the managed settings themselves. Admin setting: "Managed settings".

      - `"claude_in_slack_session_retention_days"`

        The number of days without activity after which Claude Tag sessions can be deleted, even while Claude Tag is off. Some sessions are kept longer. The value is null while this setting is off. Admin setting: "Retention policy", for Claude Tag.

      - `"security_posture_comparison_window_days"`

        How many days of changes Security Center is set to show (7 or 30).

    - `value: number or null`

  - `String object`

    A setting whose enforced value is a single string; null means no value
    is configured.

    - `type: optional "string"`

      default: string

    - `name: "claude_code_default_worker_environment_id" or "claude_code_default_worker_pool_id" or "claude_code_review_level" or 4 more`

      - `"claude_code_default_worker_environment_id"`

        The ID of the default environment for Claude Code cloud sessions. Admin setting: "Default environment".

      - `"claude_code_default_worker_pool_id"`

        The ID of the default pool of self-hosted runners for Claude Code cloud sessions. Admin setting: "Default environment".

      - `"claude_code_review_level"`

        The default level for Claude's code reviews (`low`, `medium`, or `high`). It applies to repositories that do not have their own review level.

      - `"claude_data_certified_queries_plugin_id"`

        The ID of the plugin chosen to store the organization's Claude Data certified queries. The ID is returned even when certified queries are turned off or the plugin has been deleted. The value is null if no plugin is chosen or its ID was not recorded.

      - `"claude_in_chrome_default_site_policy"`

        Whether sites are allowed or blocked by default when Claude uses a browser. With `allow`, Claude can use all sites except those in `claude_in_chrome_blocked_sites`. With `block`, Claude can use only the sites in `claude_in_chrome_allowed_sites`. Admin setting: "Default for all sites".

      - `"claude_in_slack_access_mode"`

        Who can use Claude Tag: anyone in a connected workspace, such as Slack (`open`), members who linked their Claude account (`require_linked`), or members whose role allows it (`require_permission`).

      - `"code_execution_domain_allowlist_template"`

        Which domains code execution can reach in chats and Cowork. `custom` allows the domains in `code_execution_domain_allowlist`. `package_managers` allows those domains and package managers. `full_egress` allows all domains. The value is null while network access is off. Admin setting: "Domain allowlist".

    - `value: string or null`

  - `StringList object`

    A setting whose enforced value is a list of strings.

    - `type: optional "string_list"`

      default: string_list

    - `name: "allowed_invite_domains" or "claude_in_chrome_allowed_sites" or "claude_in_chrome_blocked_sites" or 5 more`

      - `"allowed_invite_domains"`

        The email domains allowed for invitations. Some Claude Console organizations can also invite people from other domains. Admin setting in Claude Team and Enterprise: "Allowed email domains".

      - `"claude_in_chrome_allowed_sites"`

        The sites that Claude's browsers can use while `claude_in_chrome_default_site_policy` is `block`. Admin setting: "Allowed sites".

      - `"claude_in_chrome_blocked_sites"`

        The sites that Claude's browsers cannot use. `claude_in_chrome_default_site_policy` can block other sites too. Admin setting: "Blocked sites".

      - `"code_execution_domain_allowlist"`

        The domains that admins added to the allowlist for code execution in chats and Cowork. This list is empty while network access is off. Admin setting: "Additional allowed domains".

      - `"disabled_admin_request_types"`

        The kinds of request that members cannot send to their admins, such as `enable_connector`.

      - `"discoverable_domains"`

        The email domains whose users can find the organization. These users can join or ask to join. Admin setting: "Discoverable", in the list of domains.

      - `"ip_allowlist_ip_ranges"`

        The IP addresses and ranges that can access the organization. Empty while the allowlist is off. Admin setting: "IP allowlist".

      - `"support_contact_designated_groups"`

        The IDs of the groups whose members can contact Anthropic's support team. Admin setting: "Message the Anthropic team".

    - `value: array of string`

  - `ProvisioningMode object`

    How organization members are provisioned, resolved to the enforced mode.

    A configured mode is reported only while the mechanism that enforces it is
    active: just-in-time modes require single sign-on to be enabled, and SCIM
    modes require directory sync to be enabled. Otherwise `login_only` is
    reported, regardless of any stored configuration.

    - `type: optional "provisioning_mode"`

      default: provisioning_mode

    - `value: "jit_advanced" or "jit_permissive" or "login_only" or 2 more`

      How organization members are provisioned under SSO.

      - `"jit_advanced"`

      - `"jit_permissive"`

      - `"login_only"`

      - `"scim_advanced"`

      - `"scim_permissive"`

    - `name: optional "sso_provisioning_mode"`

      default: sso_provisioning_mode

  - `SkillPublishPolicy object`

    What happens when a member publishes a skill or plugin to the organization:
    `open` publishes it without review, `review` holds it for an administrator's
    approval, and `off` refuses it. A member's role can limit this further. Admin
    setting: "Publishing".

    - `type: optional "skill_publish_policy"`

      default: skill_publish_policy

    - `value: "off" or "open" or "review"`

      - `"off"`

      - `"open"`

      - `"review"`

    - `name: optional "claude_ai_skill_publish_policy"`

      default: claude_ai_skill_publish_policy

  - `CoworkOtlpContentCapture object`

    The kinds of content that Cowork's OpenTelemetry export may include. An empty
    list means none. Null means the organization has not saved a list, so each device's
    own configuration decides, or Cowork's default where a device has none.
    `assistantResponses` is always listed when `userPrompts` is.

    - `type: optional "cowork_otlp_content_capture"`

      default: cowork_otlp_content_capture

    - `value: array of "assistantResponses" or "rawApiBodies" or "toolContent" or 2 more or null`

      - `"assistantResponses"`

      - `"rawApiBodies"`

      - `"toolContent"`

      - `"toolDetails"`

      - `"userPrompts"`

    - `name: optional "cowork_otlp_content_capture"`

      default: cowork_otlp_content_capture

  - `DataRetention object`

    The data retention periods in force, keyed by the type of data they
    apply to.

    A key of `all` covers every data type and is exclusive: when present it
    is the only key. A missing key means no organization-level
    administrator-configured retention period is in force for that data type;
    Anthropic's service defaults may still apply.

    - `type: optional "data_retention"`

      default: data_retention

    - `value: map[Fixed or Indefinite]`

      - `Fixed object`

        A fixed retention window measured from each item's last activity.

        - `type: optional "fixed"`

          default: fixed

        - `duration: number`

        - `timescale: "day" or "month"`

          - `"day"`

          - `"month"`

      - `Indefinite object`

        An indefinite retention period: data is kept with no time limit.

        - `type: optional "indefinite"`

          default: indefinite

    - `name: optional "data_retention_periods"`

      default: data_retention_periods

  - `InferenceHooksConfiguration object`

    The organization's Inference hooks configuration. Present only while
    `inference_hooks_enabled` is true and an endpoint has been saved. When it is
    absent, no prompt is inspected.

    - `type: optional "inference_hooks_configuration"`

      default: inference_hooks_configuration

    - `value: object`

      How Inference hooks inspect the organization's prompts. Roles excluded from
      inspection are not reflected here. The endpoint address, request headers,
      signing secret and blocked prompt message are never included.

      - `circuit_breaker_tripped: boolean`

        Whether repeated endpoint failures have paused calls to the endpoint. While true, each prompt that would be inspected is handled as one that got no verdict.

      - `deny_message_enabled: boolean`

        Whether the blocked prompt message is turned on. When on, the administrator's message, or a default when none is configured, is added to the error shown for a denied request.

      - `enabled: boolean`

        Whether the organization's endpoint is asked for verdicts. Prompts are inspected only while `validate_prompts` is also true. False while the circuit breaker is tripped.

      - `fail_mode: "fail_closed" or "fail_open"`

        Whether a request that gets no verdict is allowed (`fail_open`) or blocked (`fail_closed`).

        - `"fail_closed"`

        - `"fail_open"`

      - `prompt_verdict_timeout_ms: number`

        The longest wait for a verdict on a prompt, in milliseconds.

      - `rbac_inclusion_enabled: boolean`

        Whether only members of selected custom roles are inspected. While true, requests not tied to a member, such as those made with an API key, are not inspected.

      - `rollout_percentage: number`

        The percentage of requests that are inspected, from 0 to 100.

      - `shadow_mode: boolean`

        Whether verdicts are only recorded. While true, requests are never blocked, whatever `fail_mode` says.

      - `validate_prompts: boolean`

        Whether prompts are inspected while `enabled` is true.

      - `validate_tool_calls: boolean`

        Whether the tool calls of an inspected request also wait for a verdict before they run. False while `validate_prompts` is false.

    - `name: optional "inference_hooks_configuration"`

      default: inference_hooks_configuration

  - `PurviewBlockedSensitivityLabels object`

    The organization's own list of blocked Microsoft Purview sensitivity labels.
    Labels blocked for the same tenant in another way, such as by another organization,
    are not included. Where label blocking is not available, listed labels may not be
    blocked.

    - `type: optional "purview_blocked_sensitivity_labels"`

      default: purview_blocked_sensitivity_labels

    - `value: array of object`

      - `entra_tenant_id: string`

        The ID of the Microsoft Entra tenant that the label belongs to.

      - `label_id: string`

        The label's ID in Microsoft Purview.

    - `name: optional "purview_blocked_sensitivity_labels"`

      default: purview_blocked_sensitivity_labels

  - `VerifiedDomains object`

    The domains verified for the organization's parent organization. The
    same for every organization under that parent, and returned only to API
    keys that are not restricted to a single organization.

    - `type: optional "verified_domains"`

      default: verified_domains

    - `value: array of object`

      - `domain: string`

        The verified domain name.

      - `idp_connection_ids: array of string`

        IDs of the IdP connections this domain routes single sign-on to, in the order they were added to the domain. Each matches an `id` in the identity_providers setting, and can be used only while its single sign-on is enabled. Empty if the domain routes to none.

      - `sso_claude_ai_enforced: boolean`

        Whether single sign-on is required to sign in to Claude.ai with an email address on this domain.

      - `sso_console_enforced: boolean`

        Whether single sign-on is required to sign in to the Claude Console with an email address on this domain.

    - `name: optional "verified_domains"`

      default: verified_domains

  - `IdentityProviders object`

    The IdP connections of the organization's parent organization, oldest
    first. The same for every organization under that parent, and returned
    only to API keys that are not restricted to a single organization.

    - `type: optional "identity_providers"`

      default: identity_providers

    - `value: array of object`

      - `id: string`

        Unique identifier for the IdP connection.

      - `directory_sync_enabled: boolean`

        Whether directory sync through this IdP connection is enabled.

      - `shown_at_sign_in: boolean`

        Whether the sign-in page lists this IdP connection while its single sign-on is enabled. When false, people can still sign in by starting from the identity provider.

      - `sso_enabled: boolean`

        Whether single sign-on through this IdP connection is enabled.

      - `sso_restricted_to_scim_directory_members: boolean`

        Whether sign-in with this IdP connection is limited to the people its SCIM directory lists as active, apart from primary owners and parent organization owners.

    - `name: optional "identity_providers"`

      default: identity_providers

  - `DefaultModel object`

    The organization-wide default model. A custom role's own default replaces it for
    that role's members, and efficient mode or the model router replaces it in unified
    Chat and Cowork. Even when the default is enforced, the model and effort level that
    a member starts with can also depend on the product and on other settings. Omitted
    when there is no single organization-wide default or it is not a publicly available
    model.

    - `type: optional "default_model"`

      default: default_model

    - `value: object`

      The model and effort level that new conversations start with.

      - `api_name: string or null`

        The default model, or null when the organization uses the model Anthropic recommends.

      - `effort_level: "high" or "low" or "max" or 2 more or null`

        The effort level set for the default model, or null when the model's own default applies.

        - `"high"`

        - `"low"`

        - `"max"`

        - `"medium"`

        - `"xhigh"`

      - `effort_level_enforced: boolean`

        Whether `effort_level` applies to new conversations that use the default model, even if the member previously chose a different level.

      - `enforced: boolean`

        Whether the default model applies to new conversations even for members who chose another model before.

    - `name: optional "default_model"`

      default: default_model

  - `ModelAccess object`

    The organization-wide access setting for each model that is publicly available
    without separate approval. What a member can use also depends on their custom
    roles, on offers the organization redeemed, and on efficient mode and the model
    router in unified Chat and Cowork. Members who have the model router turned on can
    use some models in Chat and Cowork at any effort level, even if this setting turns
    those models off or limits their effort. Other products and features can have
    similar exceptions.

    - `type: optional "model_access"`

      default: model_access

    - `value: array of object`

      - `api_name: string`

        The model.

      - `enabled: boolean`

        Whether the model is turned on for the organization.

      - `max_effort_level: "high" or "low" or "max" or 2 more or null`

        The organization-wide limit on the effort level for the model, or null when none is set.

        - `"high"`

        - `"low"`

        - `"max"`

        - `"medium"`

        - `"xhigh"`

    - `name: optional "model_access"`

      default: model_access

## Example

```bash
curl https://api.anthropic.com/v1/compliance/organizations/$ORGANIZATION_ID/settings \
    -H 'anthropic-version: 2026-10-21' \
    -H "Authorization: Bearer $ANTHROPIC_COMPLIANCE_API_KEY"
```

### Response (200)

```json
{
  "api_keys": [
    {
      "id": "id",
      "created_at": "2019-12-27T18:11:19.117Z",
      "created_by_id": "created_by_id",
      "is_active": true,
      "name": "name",
      "scopes": [
        "string"
      ],
      "expires_at": "2019-12-27T18:11:19.117Z",
      "type": "compliance_api_key"
    }
  ],
  "organization_id": "organization_id",
  "settings": [
    {
      "name": "access_transparency_enabled",
      "value": true,
      "type": "boolean"
    }
  ],
  "type": "effective_organization_settings"
}
```