---
title: Get file metadata
url: https://platform.claude.com/docs/en/api/compliance/apps/chats/files/retrieve
---

# Get file metadata

**GET** `/v1/compliance/apps/chats/files/{claude_file_id}`

Retrieves metadata for a file referenced in chat messages, without
downloading the file content. Use the sibling `/content` endpoint to
download the bytes.

## Path parameters

- `claude_file_id: string`

  The file ID (tagged ID, e.g., claude_file_abc123). Also use this endpoint for the id of any `project_file` that a project's attachments endpoint returns.

## Headers

- `"anthropic-version": string`

  The version of the Claude API to use. Send an available version on every request. A request that sends any other value, including an empty one, returns a 400 error. This endpoint treats a request that omits this header as version `2023-06-01`; some other Compliance API endpoints return a 400 error instead.

  See [API versions](https://platform.claude.com/docs/en/api/versioning?sdk=http) for the available versions.

- `"x-api-key": optional string`

## Returns

- `id: string`

  File ID

- `claude_chat_ids: array of string`

  Chats this file is attached to. A file can be referenced by messages across multiple chats.

- `created_at: string`

  File creation timestamp

  format: date-time

- `filename: string or null`

  Display name of the file, if set

- `md5: string or null`

  Lowercase hex MD5 of the file's preferred downloadable variant, as recorded at upload time. Null when no stored hash is available. The sibling `/content` endpoint also sets a `Content-MD5` header (base64 per RFC 1864) computed over the exact served bytes; when the two disagree, the header is authoritative.

- `message_ids: array of string`

  Chat message IDs this file is attached to. A file can be referenced by multiple messages.

- `mime_type: string or null`

  MIME type of the file's preferred downloadable variant (e.g. 'application/pdf'). May be null for files with no downloadable content (e.g. code-interpreter outputs).

- `purview_sensitivity_labels: Found or NotApplicable or Unreadable or NotChecked or null`

  The Microsoft Purview sensitivity labels that the file had when it was uploaded. Null when no answer is available, for example because Anthropic had not enabled this field for the organization when the file was uploaded, and always for a project file. Only `found` with an empty `labels` means that the file had no label. `found` alone does not mean that the file had one, so a rule that looks for labeled files must test the entries of `labels` and not only `type`. Treat a `type` that you do not recognize as an answer that is not known. The values come from unsigned text inside the file, so they are a signal to alert on and not proof of how the file is classified.

  - `Found object`

    The file's labels were read. If `labels` is empty, every place where a file of this type can store a label was read, and the file has no label other than ones marked disabled or removed.

    - `type: optional "found"`

      default: found

    - `labels: optional array of object`

      The labels that the file applies, in no particular order: at most 16, and no two with the same `label_id` and `entra_tenant_id`. If there is at least one, others may exist, because part of the file could not be read, the file names more than 16, or an ID in it is not a GUID.

      - `label_id: string`

        ID of the label in Microsoft Purview, a lowercase GUID.

      - `entra_tenant_id: optional string or null`

        Directory (tenant) ID of the Microsoft Entra tenant that the label belongs to, a lowercase GUID. Null or absent when the file does not name exactly one tenant for the label, or names something that is not a GUID.

      - `has_protection: optional boolean or null`

        Whether the file says that the label encrypts it. Null or absent when the file does not say.

      - `label_name: optional string or null`

        The name that the file gives the label, at most 256 characters. Returned only in file metadata and on the files of chat messages, not in the Activity Feed. It can differ from the label's display name in Microsoft Purview, so use `label_id` to look that up. Null or absent when no name was recorded, for example because the file stores no usable name or was uploaded before Anthropic began recording names.

      - `set_at: optional string or null`

        When the file says the label was applied, in UTC and whole seconds. Null or absent when it gives no time that can be read.

        format: date-time

  - `NotApplicable object`

    Labels are not read from files of this type, whether or not such a file could hold one.

    - `type: optional "not_applicable"`

      default: not_applicable

  - `Unreadable object`

    No label could be read because of the file itself, for example because it is damaged or in an older Office format such as .doc.

    - `type: optional "unreadable"`

      default: unreadable

  - `NotChecked object`

    The read was not made or not completed for a reason that has nothing to do with the file's content, such as a timeout.

    - `type: optional "not_checked"`

      default: not_checked

- `size_bytes: number or null`

  Size in bytes of the file's preferred downloadable variant, if known

## Example

```bash
curl https://api.anthropic.com/v1/compliance/apps/chats/files/$CLAUDE_FILE_ID \
    -H 'anthropic-version: 2026-10-21' \
    -H "Authorization: Bearer $ANTHROPIC_COMPLIANCE_API_KEY"
```

### Response (200)

```json
{
  "id": "claude_file_xyz789",
  "filename": "quarterly_report.pdf",
  "mime_type": "application/pdf",
  "size_bytes": 1048576,
  "md5": "5d41402abc4b2a76b9719d911017c592",
  "created_at": "2024-01-15T10:30:00Z",
  "message_ids": [
    "claude_chat_msg_abc123"
  ],
  "claude_chat_ids": [
    "claude_chat_def456"
  ]
}
```