---
title: Get project details
url: https://platform.claude.com/docs/en/api/compliance/apps/projects/retrieve
---

# Get project details

**GET** `/v1/compliance/apps/projects/{project_id}`

Get detailed information for a specific project.

## Path parameters

- `project_id: string`

  The project ID, as the list endpoint returns it (e.g., claude_proj_abc123)

## Headers

- `"anthropic-version": string`

  The version of the Claude API to use. Send an available version on every request. A request that sends any other value, including an empty one, returns a 400 error. This endpoint treats a request that omits this header as version `2023-06-01`; some other Compliance API endpoints return a 400 error instead.

  See [API versions](https://platform.claude.com/docs/en/api/versioning?sdk=http) for the available versions.

- `"x-api-key": optional string`

## Returns

- `id: string`

  Project identifier. Opaque: more than one prefix is in use (`claude_proj_`, `chan_`), so compare identifiers as whole strings and read a project's kind from `is_coordinated`.

- `attachments_count: number`

  Number of attachments contained within this project

- `chats_count: number`

  Number of conversations contained within this project: its chats or, when `is_coordinated` is true, its remote sessions, counted up to 5,000

- `created_at: string`

  Project creation timestamp

  format: date-time

- `deleted_at: string or null`

  Timestamp when the project was deleted by an end user, or null otherwise. Always null when `is_coordinated` is true.

  format: date-time

- `description: string`

  Project description

- `href: string or null`

  URL to view this project in claude.ai

- `instructions: string`

  Project's custom instructions / prompt

- `is_coordinated: boolean`

  If true, the project's conversations are remote sessions; if false, they are chats

- `is_private: boolean`

  If false, the project is visible to all organization members; if true the project is accessible only to the creator and specified collaborators. Always true when `is_coordinated` is true.

- `name: string`

  Project name

- `organization_uuid: string`

  Organization UUID this project belongs to

- `tags: map[string]`

  The project's tags, as each tag key's text mapped to its value's text. Empty when tags aren't served for the project, so empty doesn't always mean that it has none.

- `updated_at: string`

  Project last update timestamp. When `is_coordinated` is true, it moves only when the project's own record changes: a message in one of its sessions does not move it.

  format: date-time

- `user: object or null`

  Project creator information, or null if the creator's account has been deleted or the creator is no longer a member of an organization the key may read

  - `id: string`

    User identifier (tagged ID)

  - `email_address: string`

    User's email address

- `organization_id: string`

  **Deprecated**

  Organization identifier (tagged ID)

## Example

```bash
curl https://api.anthropic.com/v1/compliance/apps/projects/$PROJECT_ID \
    -H 'anthropic-version: 2026-10-21' \
    -H "Authorization: Bearer $ANTHROPIC_COMPLIANCE_API_KEY"
```

### Response (200)

```json
{
  "id": "claude_proj_01Nm7PqRsTuVwXyZaBcDeFgH",
  "attachments_count": 3,
  "chats_count": 14,
  "created_at": "2025-03-12T18:22:41.123456Z",
  "deleted_at": "2019-12-27T18:11:19.117Z",
  "description": "Planning and research for the Q3 launch",
  "href": "https://claude.ai/project/3c9d2e1f-7a6b-4c58-9d3e-2f1a7b6c5d48",
  "instructions": "Focus on concise, actionable answers.",
  "is_coordinated": true,
  "is_private": true,
  "name": "Q3 Product Launch",
  "organization_id": "org_015eofRkKpogX7uDKUyvBTph",
  "organization_uuid": "a1b2c3d4-e5f6-4789-a012-3456789abcde",
  "tags": {
    "cost_code": "CC-100"
  },
  "updated_at": "2025-03-14T09:05:17.456789Z",
  "user": {
    "id": "user_01WxYzAbCdEfGhJkMnPqRsTu",
    "email_address": "jane.doe@example.com"
  }
}
```