---
title: Get project document content
url: https://platform.claude.com/docs/en/api/compliance/apps/projects/documents/retrieve
---

# Get project document content

**GET** `/v1/compliance/apps/projects/documents/{document_id}`

Get detailed information for a specific project document.

## Path parameters

- `document_id: string`

  The document ID (tagged ID, e.g., claude_proj_doc_abc123)

## Headers

- `"anthropic-version": string`

  The version of the Claude API to use. Send an available version on every request. A request that sends any other value, including an empty one, returns a 400 error. This endpoint treats a request that omits this header as version `2023-06-01`; some other Compliance API endpoints return a 400 error instead.

  See [API versions](https://platform.claude.com/docs/en/api/versioning?sdk=http) for the available versions.

- `"x-api-key": optional string`

## Returns

- `id: string`

  Project document identifier (tagged ID)

- `content: string`

  Document text content

- `created_at: string`

  Document creation timestamp

  format: date-time

- `filename: string`

  Document filename

- `user: object or null`

  Document creator information, or null if the creator's account has been deleted or the creator is no longer a member of an organization the key may read

  - `id: string`

    User identifier (tagged ID)

  - `email_address: string`

    User's email address

## Example

```bash
curl https://api.anthropic.com/v1/compliance/apps/projects/documents/$DOCUMENT_ID \
    -H 'anthropic-version: 2026-10-21' \
    -H "Authorization: Bearer $ANTHROPIC_COMPLIANCE_API_KEY"
```

### Response (200)

```json
{
  "id": "claude_proj_doc_01Qr8StUvWxYzAbCdEfGhJjK",
  "content": "# Design notes\n\n- Item one\n- Item two\n",
  "created_at": "2025-03-12T18:22:41.123456Z",
  "filename": "design-notes.txt",
  "user": {
    "id": "user_01WxYzAbCdEfGhJkMnPqRsTu",
    "email_address": "jane.doe@example.com"
  }
}
```