---
title: Get project document metadata
url: https://platform.claude.com/docs/en/api/compliance/apps/projects/documents/metadata
---

# Get project document metadata

**GET** `/v1/compliance/apps/projects/documents/{document_id}/metadata`

Returns metadata for a project document, without the content body.

Use the sibling `GET /v1/compliance/apps/projects/documents/{document_id}`
endpoint to fetch the document text. The `md5` and `size_bytes`
fields here are computed over the UTF-8 encoding of that text, so a DLP
consumer can dedupe or match hashes without downloading every document.

## Path parameters

- `document_id: string`

  The document ID (tagged ID, e.g., claude_proj_doc_abc123)

## Headers

- `"anthropic-version": string`

  The version of the Claude API to use. Send an available version on every request. A request that sends any other value, including an empty one, returns a 400 error. This endpoint treats a request that omits this header as version `2023-06-01`; some other Compliance API endpoints return a 400 error instead.

  See [API versions](https://platform.claude.com/docs/en/api/versioning?sdk=http) for the available versions.

- `"x-api-key": optional string`

## Returns

- `id: string`

  Project document identifier (tagged ID)

- `claude_project_id: string`

  The project this document belongs to

- `created_at: string`

  Document creation timestamp

  format: date-time

- `filename: string`

  Document filename

- `md5: string`

  Lowercase hex MD5 of the document content (UTF-8 encoded). Matches the `content` field returned by the sibling content endpoint.

- `mime_type: "text/plain"`

  MIME type of the document content, always plain text

  default: text/plain

- `size_bytes: number`

  Size in bytes of the document content (UTF-8 encoded)

- `user: object or null`

  Document creator information, or null if the creator's account has been deleted or the creator is no longer a member of an organization the key may read

  - `id: string`

    User identifier (tagged ID)

  - `email_address: string`

    User's email address

## Example

```bash
curl https://api.anthropic.com/v1/compliance/apps/projects/documents/$DOCUMENT_ID/metadata \
    -H 'anthropic-version: 2026-10-21' \
    -H "Authorization: Bearer $ANTHROPIC_COMPLIANCE_API_KEY"
```

### Response (200)

```json
{
  "id": "id",
  "claude_project_id": "claude_project_id",
  "created_at": "2019-12-27T18:11:19.117Z",
  "filename": "filename",
  "md5": "md5",
  "mime_type": "text/plain",
  "size_bytes": 0,
  "user": {
    "id": "user_01WxYzAbCdEfGhJkMnPqRsTu",
    "email_address": "jane.doe@example.com"
  }
}
```