---
title: Groups
url: https://platform.claude.com/docs/en/api/compliance/groups
---

# Groups

## List Compliance Groups

**GET** `/v1/compliance/groups`

List Compliance Groups

### Query parameters

- `limit: optional number`

  Maximum results (default: 500, max: 1000)

  default: 500, minimum: 1, maximum: 1000

- `name_prefix: optional string`

  Filter groups by name prefix

  default: ""

- `page: optional string`

  Opaque pagination token from a previous response's `next_page` field. Pass this to retrieve the next page of results. Clients should treat this value as an opaque string and not attempt to parse or interpret its contents, as the format may change without notice.

### Headers

- `"anthropic-version": string`

  The version of the Claude API to use. Send an available version on every request. A request that sends any other value, including an empty one, returns a 400 error. This endpoint treats a request that omits this header as version `2023-06-01`; some other Compliance API endpoints return a 400 error instead.

  See [API versions](https://platform.claude.com/docs/en/api/versioning?sdk=http) for the available versions.

- `"x-api-key": optional string`

### Returns

- `data: array of object`

  List of groups

  - `id: string`

    Group identifier (tagged ID)

  - `created_at: string or null`

    Group creation timestamp (RFC 3339)

    format: date-time

  - `description: string`

    Group description

  - `name: string`

    Group name

  - `roles: array of string or null`

    Role IDs assigned to this group.

  - `source_type: string`

    How the group was created ('direct' or 'scim')

  - `updated_at: string or null`

    Group last-updated timestamp (RFC 3339)

    format: date-time

- `has_more: boolean`

  Whether more records exist beyond the current result set

- `next_page: string or null`

  Token to retrieve the next page. Use this as the 'page' parameter in your next request

### Example

```bash
curl https://api.anthropic.com/v1/compliance/groups \
    -H 'anthropic-version: 2026-10-21' \
    -H "Authorization: Bearer $ANTHROPIC_COMPLIANCE_API_KEY"
```

#### Response (200)

```json
{
  "data": [
    {
      "id": "rbac_group_012rppKaSVsmTo6NqRDXQXNF",
      "created_at": "2025-03-12T18:22:41.123456Z",
      "description": "All members of the engineering organization",
      "name": "Engineering Team",
      "roles": [
        "rbac_role_01SGBg3kEnZrdsVR2QmyJbvD",
        "rbac_role_01HtCd4mFoAseWS3RnzKcwE7"
      ],
      "source_type": "scim",
      "updated_at": "2025-03-14T09:05:17.456789Z"
    }
  ],
  "has_more": true,
  "next_page": "cGFnZV90b2tlbl9leGFtcGxlXzE3MzQ1Njc4OTA="
}
```

## Get Compliance Group

**GET** `/v1/compliance/groups/{group_id}`

Get Compliance Group

### Path parameters

- `group_id: string`

  The group ID (tagged ID, e.g., rbac_group_abc123)

### Headers

- `"anthropic-version": string`

  The version of the Claude API to use. Send an available version on every request. A request that sends any other value, including an empty one, returns a 400 error. This endpoint treats a request that omits this header as version `2023-06-01`; some other Compliance API endpoints return a 400 error instead.

  See [API versions](https://platform.claude.com/docs/en/api/versioning?sdk=http) for the available versions.

- `"x-api-key": optional string`

### Returns

- `id: string`

  Group identifier (tagged ID)

- `created_at: string or null`

  Group creation timestamp (RFC 3339)

  format: date-time

- `description: string`

  Group description

- `name: string`

  Group name

- `roles: array of string or null`

  Role IDs assigned to this group.

- `source_type: string`

  How the group was created ('direct' or 'scim')

- `updated_at: string or null`

  Group last-updated timestamp (RFC 3339)

  format: date-time

### Example

```bash
curl https://api.anthropic.com/v1/compliance/groups/$GROUP_ID \
    -H 'anthropic-version: 2026-10-21' \
    -H "Authorization: Bearer $ANTHROPIC_COMPLIANCE_API_KEY"
```

#### Response (200)

```json
{
  "id": "rbac_group_012rppKaSVsmTo6NqRDXQXNF",
  "created_at": "2025-03-12T18:22:41.123456Z",
  "description": "All members of the engineering organization",
  "name": "Engineering Team",
  "roles": [
    "rbac_role_01SGBg3kEnZrdsVR2QmyJbvD",
    "rbac_role_01HtCd4mFoAseWS3RnzKcwE7"
  ],
  "source_type": "scim",
  "updated_at": "2025-03-14T09:05:17.456789Z"
}
```

## Domain types

### Group Retrieve Response

- `GroupRetrieveResponse object`

  Group information for compliance responses.

  - `id: string`

    Group identifier (tagged ID)

  - `created_at: string or null`

    Group creation timestamp (RFC 3339)

    format: date-time

  - `description: string`

    Group description

  - `name: string`

    Group name

  - `roles: array of string or null`

    Role IDs assigned to this group.

  - `source_type: string`

    How the group was created ('direct' or 'scim')

  - `updated_at: string or null`

    Group last-updated timestamp (RFC 3339)

    format: date-time

### Group List Response

- `GroupListResponse object`

  Group information for compliance responses.

  - `id: string`

    Group identifier (tagged ID)

  - `created_at: string or null`

    Group creation timestamp (RFC 3339)

    format: date-time

  - `description: string`

    Group description

  - `name: string`

    Group name

  - `roles: array of string or null`

    Role IDs assigned to this group.

  - `source_type: string`

    How the group was created ('direct' or 'scim')

  - `updated_at: string or null`

    Group last-updated timestamp (RFC 3339)

    format: date-time

## Groups › Members

### List Compliance Group Members

**GET** `/v1/compliance/groups/{group_id}/members`

List Compliance Group Members

#### Path parameters

- `group_id: string`

  The group ID (tagged ID, e.g., rbac_group_abc123)

#### Query parameters

- `limit: optional number`

  Maximum results (default: 500, max: 1000)

  default: 500, minimum: 1, maximum: 1000

- `page: optional string`

  Opaque pagination token from a previous response's `next_page` field. Pass this to retrieve the next page of results. Clients should treat this value as an opaque string and not attempt to parse or interpret its contents, as the format may change without notice.

#### Headers

- `"anthropic-version": string`

  The version of the Claude API to use. Send an available version on every request. A request that sends any other value, including an empty one, returns a 400 error. This endpoint treats a request that omits this header as version `2023-06-01`; some other Compliance API endpoints return a 400 error instead.

  See [API versions](https://platform.claude.com/docs/en/api/versioning?sdk=http) for the available versions.

- `"x-api-key": optional string`

#### Returns

- `data: array of object`

  List of group members

  - `created_at: string or null`

    Membership creation timestamp (RFC 3339)

    format: date-time

  - `email: string`

    Member email address

  - `updated_at: string or null`

    Membership last-updated timestamp (RFC 3339)

    format: date-time

  - `user_id: string`

    Member user identifier (tagged ID)

- `has_more: boolean`

  Whether more records exist beyond the current result set

- `next_page: string or null`

  Token to retrieve the next page. Use this as the 'page' parameter in your next request

#### Example

```bash
curl https://api.anthropic.com/v1/compliance/groups/$GROUP_ID/members \
    -H 'anthropic-version: 2026-10-21' \
    -H "Authorization: Bearer $ANTHROPIC_COMPLIANCE_API_KEY"
```

##### Response (200)

```json
{
  "data": [
    {
      "created_at": "2025-03-12T18:22:41.123456Z",
      "email": "jane.doe@example.com",
      "updated_at": "2025-03-14T09:05:17.456789Z",
      "user_id": "user_01WxYzAbCdEfGhJkMnPqRsTu"
    }
  ],
  "has_more": true,
  "next_page": "cGFnZV90b2tlbl9leGFtcGxlXzE3MzQ1Njc4OTA="
}
```