---
title: List chats
url: https://platform.claude.com/docs/en/api/compliance/apps/chats/list
---

# List chats

**GET** `/v1/compliance/apps/chats`

Lists chat metadata with filtering capabilities for targeted
compliance review. Results are sorted chronologically (time ascending)
by the `order_by` key, with ties broken by id.

Incremental polling with `order_by=updated_at` returns a chat again
after it receives a new message, is moved into or out of a project, or
is deleted in claude.ai. A chat is not guaranteed to be returned again
after other edits, such as a rename.

**Deprecation notice:** Combining `user_ids[]` with any `updated_at.*`
filter is deprecated and will be rejected with HTTP 400 after
2026-09-22. For incremental polling by update time, omit `user_ids[]`
and set `order_by=updated_at` with `after_id` cursor pagination —
this returns the same chats across the whole organization in a single
request stream. For per-user listing, use `created_at.*` filters (or
no time filter) with the default `order_by`. `user_ids[]` with
`order_by=updated_at` is already rejected.

## Query parameters

- `after_id: optional string`

  Pagination cursor for retrieving the next page of results. To paginate, pass the `last_id` value from the most recent response. Clients should treat this value as an opaque string and not attempt to parse or interpret its contents, as the format may change without notice.

- `before_id: optional string`

  Pagination cursor for retrieving the previous page of results. To paginate, pass the `first_id` value from the most recent response. Clients should treat this value as an opaque string and not attempt to parse or interpret its contents, as the format may change without notice.

- `created_at: optional object`

  - `gt: optional string`

    Filter chats created after this time (RFC 3339 format)

    format: date-time

  - `gte: optional string`

    Filter chats created at or after this time (RFC 3339 format)

    format: date-time

  - `lt: optional string`

    Filter chats created before this time (RFC 3339 format)

    format: date-time

  - `lte: optional string`

    Filter chats created at or before this time (RFC 3339 format)

    format: date-time

- `limit: optional number`

  Maximum results (default: 100, max: 1000)

  default: 100, minimum: 1, maximum: 1000

- `order_by: optional "created_at" or "updated_at"`

  Sort key for results. `created_at` (default) sorts by chat creation time. `updated_at` sorts by last update time and is only supported for org-wide queries (omit user_ids[]). For org-wide queries, any time filter must match the sort key: `created_at.*` filters require `order_by=created_at`, and `updated_at.*` filters require `order_by=updated_at`.

  default: created_at

  - `"created_at"`

  - `"updated_at"`

- `"organization_ids[]": optional array of string`

  Filter by organization IDs (accepts `org_...` or organization UUID). Enumerate IDs via `GET /v1/compliance/organizations`.

- `"project_ids[]": optional array of string`

  Filter by project IDs. Enumerate IDs via `GET /v1/compliance/apps/projects`. A project whose `is_coordinated` is true holds no chats, so its ID adds none. Requires user_ids[]; not supported for org-wide queries.

- `updated_at: optional object`

  - `gt: optional string`

    Filter chats updated after this time (RFC 3339 format). Combining updated_at filters with `user_ids[]` is deprecated and will be rejected after 2026-09-22; for updated_at-windowed polling, omit `user_ids[]` and use `order_by=updated_at` with `after_id` pagination.

    format: date-time

  - `gte: optional string`

    Filter chats updated at or after this time (RFC 3339 format). Combining updated_at filters with `user_ids[]` is deprecated and will be rejected after 2026-09-22; for updated_at-windowed polling, omit `user_ids[]` and use `order_by=updated_at` with `after_id` pagination.

    format: date-time

  - `lt: optional string`

    Filter chats updated before this time (RFC 3339 format). Combining updated_at filters with `user_ids[]` is deprecated and will be rejected after 2026-09-22; for updated_at-windowed polling, omit `user_ids[]` and use `order_by=updated_at` with `after_id` pagination.

    format: date-time

  - `lte: optional string`

    Filter chats updated at or before this time (RFC 3339 format). Combining updated_at filters with `user_ids[]` is deprecated and will be rejected after 2026-09-22; for updated_at-windowed polling, omit `user_ids[]` and use `order_by=updated_at` with `after_id` pagination.

    format: date-time

- `"user_ids[]": optional array of string`

  Filter to chats created by specific users (max 10 per request). Omit for an org-wide query. Enumerate IDs via `GET /v1/compliance/organizations/{org_uuid}/users`. Deprecated combination: passing `user_ids[]` together with any `updated_at.*` filter is deprecated and will be rejected after 2026-09-22. For `updated_at`-windowed polling, omit `user_ids[]` and use `order_by=updated_at` with `after_id` pagination.

  maxItems: 10

## Headers

- `"anthropic-version": string`

  The version of the Claude API to use. Send an available version on every request. A request that sends any other value, including an empty one, returns a 400 error. This endpoint treats a request that omits this header as version `2023-06-01`; some other Compliance API endpoints return a 400 error instead.

  See [API versions](https://platform.claude.com/docs/en/api/versioning?sdk=http) for the available versions.

- `"x-api-key": optional string`

## Returns

- `data: array of object`

  List of chat metadata sorted chronologically by the request's `order_by` key (default `created_at`), tie break by id. A page can hold fewer than `limit` chats, even none, while `has_more` is true.

  - `id: string`

    Chat ID

  - `created_at: string`

    Creation timestamp

    format: date-time

  - `deleted_at: string or null`

    Deletion timestamp if deleted

    format: date-time

  - `href: string`

    URL to view this chat in claude.ai

  - `model: string or null`

    Model selected for this chat (e.g. 'claude-opus-5'). May be null for legacy chats that never had a model recorded.

  - `name: string`

    Chat name. Empty when `deleted_at` is set.

  - `organization_uuid: string`

    Organization UUID this chat belongs to

  - `project_id: string or null`

    Project ID this chat belongs to

  - `tags: map[string]`

    The tags set on the chat itself, as each tag key's text mapped to its value's text. A project's tags aren't included. Empty when the chat has no tags, when `deleted_at` is set, while the chat is in a project, or when its tags aren't served, so empty doesn't always mean that the chat has none.

  - `updated_at: string`

    Last update timestamp. Updated when the chat receives a new message, is moved into or out of a project, or is deleted in claude.ai. Other edits, such as renaming the chat, are not guaranteed to change it.

    format: date-time

  - `user: object or null`

    The user who created the chat. Null when the API key is restricted to one organization and the creator is no longer a member of it.

    - `id: string`

      User identifier

    - `email_address: string`

      User's email address

  - `organization_id: string`

    **Deprecated**

    Organization ID this chat belongs to

- `first_id: string or null`

  Opaque pagination cursor for the start of the current result set. Pass as `before_id` on the next request to page backwards. Backward pagination is only supported for per-user queries (`user_ids[]` set); org-wide queries do not accept `before_id`. Clients should treat this value as an opaque string and not attempt to parse or interpret its contents, as the format may change without notice. Set whenever `has_more` is true, even on an empty page.

- `has_more: boolean`

  Whether more records may exist beyond the current result set

- `last_id: string or null`

  Opaque pagination cursor for the end of the current result set. Pass as `after_id` on the next request to page forwards. Clients should treat this value as an opaque string and not attempt to parse or interpret its contents, as the format may change without notice. Set whenever `has_more` is true, even on an empty page.

## Example

```bash
curl https://api.anthropic.com/v1/compliance/apps/chats \
    -H 'anthropic-version: 2026-10-21' \
    -H "Authorization: Bearer $ANTHROPIC_COMPLIANCE_API_KEY"
```

### Response (200)

```json
{
  "data": [
    {
      "id": "claude_chat_abc123",
      "name": "Product Requirements Discussion",
      "created_at": "2025-06-07T08:09:10Z",
      "updated_at": "2025-06-07T09:10:11Z",
      "organization_id": "org_abc123",
      "organization_uuid": "abcdef01-2345-6789-abcd-ef0123456789",
      "project_id": "claude_proj_xyz789",
      "model": "claude-opus-5",
      "user": {
        "id": "user_xyz456",
        "email_address": "user@example.com"
      },
      "tags": {},
      "href": "https://claude.ai/chat/abcdef01-2345-6789-abcd-ef0123456789"
    }
  ],
  "has_more": false,
  "first_id": "eyJrIjogImNyZWF0ZWRfYXQiLCAidCI6ICIyMDI1LTA2LTA3VDA4OjA5OjEwKzAwOjAwIiwgImlkIjogImFiY2RlZjAxLTIzNDUtNjc4OS1hYmNkLWVmMDEyMzQ1Njc4OSJ9",
  "last_id": "eyJrIjogImNyZWF0ZWRfYXQiLCAidCI6ICIyMDI1LTA2LTA3VDA4OjA5OjEwKzAwOjAwIiwgImlkIjogImFiY2RlZjAxLTIzNDUtNjc4OS1hYmNkLWVmMDEyMzQ1Njc4OSJ9"
}
```