---
title: List Code Artifacts
url: https://platform.claude.com/docs/en/api/compliance/apps/code/artifacts/list
---

# List Code Artifacts

**GET** `/v1/compliance/apps/code/artifacts`

List Artifacts owned by organizations under the parent organization.

Results are sorted by Artifact identifier. Pages may be short or empty
while `next_page` is still set — continue until `next_page` is absent.
Artifacts are sorted by identifier (not creation time): an Artifact
published during an export may land before the cursor and be omitted, so
for a point-in-time-complete export re-enumerate after publishing
quiesces.

Artifacts that have been permanently deleted or removed by data
retention are not returned, and neither are Artifacts owned by a
since-deleted child organization. Artifacts listed in a chat message's
`artifacts` field are a separate resource and are not returned here;
download those with
`GET /v1/compliance/apps/artifacts/{artifact_version_id}/content`.

## Query parameters

- `limit: optional number`

  Maximum results (default: 20, max: 100)

  default: 20, minimum: 1, maximum: 100

- `"organization_ids[]": optional array of string`

  Filter by organization IDs (accepts `org_...` or organization UUID, up to 500). Enumerate IDs via `GET /v1/compliance/organizations`.

  maxItems: 500

- `page: optional string`

  Opaque pagination token from a previous response's `next_page` field. Pass this to retrieve the next page of results. Clients should treat this value as an opaque string and not attempt to parse or interpret its contents, as the format may change without notice.

- `updated_at: optional object`

  - `gt: optional string`

    Return only Artifacts updated after this time (RFC 3339 format). See `updated_at.gte` for the completeness caveat.

    format: date-time

  - `gte: optional string`

    Return only Artifacts updated at or after this time (RFC 3339 format). Time filters match an eventually-consistent index and Artifacts published before this field was recorded never match — omit the time filter for compliance-complete enumeration. For incremental export, apply a generous overlap margin between windows and dedupe by `id`: adjacent tiling silently misses items whose index update lagged their publish. Folder changes, such as sharing or unsharing a folder or moving an Artifact or folder, can change `read_mode` without changing `updated_at`, so time filters do not pick up those changes. To see an Artifact's current `read_mode`, omit the time filter.

    format: date-time

  - `lt: optional string`

    Return only Artifacts updated before this time (RFC 3339 format). Multiple time operators are AND-ed to the tightest bound. See `updated_at.gte` for the completeness caveat.

    format: date-time

  - `lte: optional string`

    Return only Artifacts updated at or before this time (RFC 3339 format). See `updated_at.gte` for the completeness caveat.

    format: date-time

- `"user_ids[]": optional array of string`

  Filter by owner user IDs (up to 200). Enumerate IDs via `GET /v1/compliance/organizations/{org_uuid}/users`.

  maxItems: 200

## Headers

- `"anthropic-version": string`

  The version of the Claude API to use. Send an available version on every request. A request that sends any other value, including an empty one, returns a 400 error. This endpoint treats a request that omits this header as version `2023-06-01`; some other Compliance API endpoints return a 400 error instead.

  See [API versions](https://platform.claude.com/docs/en/api/versioning?sdk=http) for the available versions.

- `"x-api-key": optional string`

## Returns

- `data: array of object`

  Page of Artifacts

  - `id: string`

    Artifact identifier (tagged ID)

  - `artifact_type: "claude_dashboards" or "claude_design" or "claude_design_systems" or 6 more`

    Which kind of Artifact this is: `code` for a page or site that was not made from an Artifact type, whichever Claude product it came from (for example Claude Code, chat or Cowork), or the built-in Artifact type it was made from — `claude_docs` (Claude Docs), `claude_slides` (Slides), `claude_design` (Design), `claude_design_systems` (a design system), `claude_motion` (Motion), `claude_dashboards` (Dashboards) or `claude_sheets` (Claude Sheets). `other` is an Artifact made from a built-in type this list does not name yet.

    - `"claude_dashboards"`

    - `"claude_design"`

    - `"claude_design_systems"`

    - `"claude_docs"`

    - `"claude_motion"`

    - `"claude_sheets"`

    - `"claude_slides"`

    - `"code"`

    - `"other"`

  - `name: string or null`

    The Artifact's current title, or null if none is recorded. Unlike `versions[].name`, it never falls back to a version identifier. It holds the title even when `versions` is empty, which is the case for a Claude Doc or a Claude Sheet. If nobody has named the Artifact, it can be a default title. It can differ from the title of the version that `published_version_id` names, and a Doc's title can differ from the first heading in its export.

  - `organization_uuid: string`

    Organization UUID this Artifact belongs to

  - `owner_user_id: string or null`

    Artifact owner's user identifier (tagged ID), or null for Artifacts published by an agent session rather than a user account. When set, it survives after the owner's account is deleted or the owner leaves every organization under the parent.

  - `published_version_id: string or null`

    Identifier of the version a non-owner viewer would render when `read_mode` permits them — the version the owner has pinned for non-owner readers if one is pinned, otherwise the owner's latest. When `read_mode` is `owner` no non-owner renders any version; the field still reports which version would be served were read_mode widened. Null for a Claude Doc or a Claude Sheet; see `versions`.

  - `read_mode: "org" or "owner" or "public" or "users"`

    Who can view this Artifact: only its owner, a named set of users, every member of its organization, or anyone on the internet (`public`)

    - `"org"`

    - `"owner"`

    - `"public"`

    - `"users"`

  - `updated_at: string or null`

    Artifact last update timestamp, or null for Artifacts published before this field was recorded

    format: date-time

  - `user: object or null`

    Artifact owner with email, or null if the Artifact was published by an agent session, the owner's account has been deleted, or the owner is no longer a member of an organization the key may read

    - `id: string`

      User identifier (tagged ID)

    - `email_address: string`

      User's email address

  - `versions: array of object`

    Up to roughly 20 most-recently-published versions of this Artifact (older versions are not retained). Metadata only — use `GET /v1/compliance/apps/code/artifacts/{artifact_id}/versions/{version_id}` to download a version's content. Empty for a Claude Doc or a Claude Sheet, because their versions hold only the web page that displays them, not the Doc's text or the Sheet's data. Download a Doc's text or a Sheet's data with `GET /v1/compliance/apps/code/artifacts/{artifact_id}/content?multi_file_format=zip`.

    - `id: string`

      Opaque version identifier

    - `created_at: string or null`

      When this version was published

      format: date-time

    - `name: string`

      Artifact title at this version. Falls back to the version identifier when the title for an older version is no longer retained.

- `has_more: boolean`

  Whether `next_page` is set. May be true for a page whose next page is empty — continue until `next_page` is absent.

- `next_page: string or null`

  Token to retrieve the next page. Use this as the 'page' parameter in your next request

## Example

```bash
curl https://api.anthropic.com/v1/compliance/apps/code/artifacts \
    -H 'anthropic-version: 2026-10-21' \
    -H "Authorization: Bearer $ANTHROPIC_COMPLIANCE_API_KEY"
```

### Response (200)

```json
{
  "data": [
    {
      "id": "cart_01Tu9VwXyZaBcDeFgHiJkLmN",
      "artifact_type": "code",
      "name": "Team dashboard",
      "organization_uuid": "a1b2c3d4-e5f6-4789-a012-3456789abcde",
      "owner_user_id": "user_01WxYzAbCdEfGhJkMnPqRsTu",
      "published_version_id": "1741803761-9f3a",
      "read_mode": "org",
      "updated_at": "2025-03-14T09:05:17.456789Z",
      "user": {
        "id": "user_01WxYzAbCdEfGhJkMnPqRsTu",
        "email_address": "jane.doe@example.com"
      },
      "versions": [
        {
          "id": "1741803761-9f3a",
          "created_at": "2025-03-12T18:22:41.123456Z",
          "name": "Team dashboard"
        }
      ]
    }
  ],
  "has_more": true,
  "next_page": "cGFnZV90b2tlbl9leGFtcGxlXzE3MzQ1Njc4OTA="
}
```