---
title: List Compliance Group Members
url: https://platform.claude.com/docs/en/api/compliance/groups/members/list
---

# List Compliance Group Members

**GET** `/v1/compliance/groups/{group_id}/members`

List Compliance Group Members

## Path parameters

- `group_id: string`

  The group ID (tagged ID, e.g., rbac_group_abc123)

## Query parameters

- `limit: optional number`

  Maximum results (default: 500, max: 1000)

  default: 500, minimum: 1, maximum: 1000

- `page: optional string`

  Opaque pagination token from a previous response's `next_page` field. Pass this to retrieve the next page of results. Clients should treat this value as an opaque string and not attempt to parse or interpret its contents, as the format may change without notice.

## Headers

- `"anthropic-version": string`

  The version of the Claude API to use. Send an available version on every request. A request that sends any other value, including an empty one, returns a 400 error. This endpoint treats a request that omits this header as version `2023-06-01`; some other Compliance API endpoints return a 400 error instead.

  See [API versions](https://platform.claude.com/docs/en/api/versioning?sdk=http) for the available versions.

- `"x-api-key": optional string`

## Returns

- `data: array of object`

  List of group members

  - `created_at: string or null`

    Membership creation timestamp (RFC 3339)

    format: date-time

  - `email: string`

    Member email address

  - `updated_at: string or null`

    Membership last-updated timestamp (RFC 3339)

    format: date-time

  - `user_id: string`

    Member user identifier (tagged ID)

- `has_more: boolean`

  Whether more records exist beyond the current result set

- `next_page: string or null`

  Token to retrieve the next page. Use this as the 'page' parameter in your next request

## Example

```bash
curl https://api.anthropic.com/v1/compliance/groups/$GROUP_ID/members \
    -H 'anthropic-version: 2026-10-21' \
    -H "Authorization: Bearer $ANTHROPIC_COMPLIANCE_API_KEY"
```

### Response (200)

```json
{
  "data": [
    {
      "created_at": "2025-03-12T18:22:41.123456Z",
      "email": "jane.doe@example.com",
      "updated_at": "2025-03-14T09:05:17.456789Z",
      "user_id": "user_01WxYzAbCdEfGhJkMnPqRsTu"
    }
  ],
  "has_more": true,
  "next_page": "cGFnZV90b2tlbl9leGFtcGxlXzE3MzQ1Njc4OTA="
}
```