---
title: List Compliance Groups
url: https://platform.claude.com/docs/en/api/compliance/groups/list
---

# List Compliance Groups

**GET** `/v1/compliance/groups`

List Compliance Groups

## Query parameters

- `limit: optional number`

  Maximum results (default: 500, max: 1000)

  default: 500, minimum: 1, maximum: 1000

- `name_prefix: optional string`

  Filter groups by name prefix

  default: ""

- `page: optional string`

  Opaque pagination token from a previous response's `next_page` field. Pass this to retrieve the next page of results. Clients should treat this value as an opaque string and not attempt to parse or interpret its contents, as the format may change without notice.

## Headers

- `"anthropic-version": string`

  The version of the Claude API to use. Send an available version on every request. A request that sends any other value, including an empty one, returns a 400 error. This endpoint treats a request that omits this header as version `2023-06-01`; some other Compliance API endpoints return a 400 error instead.

  See [API versions](https://platform.claude.com/docs/en/api/versioning?sdk=http) for the available versions.

- `"x-api-key": optional string`

## Returns

- `data: array of object`

  List of groups

  - `id: string`

    Group identifier (tagged ID)

  - `created_at: string or null`

    Group creation timestamp (RFC 3339)

    format: date-time

  - `description: string`

    Group description

  - `name: string`

    Group name

  - `roles: array of string or null`

    Role IDs assigned to this group.

  - `source_type: string`

    How the group was created ('direct' or 'scim')

  - `updated_at: string or null`

    Group last-updated timestamp (RFC 3339)

    format: date-time

- `has_more: boolean`

  Whether more records exist beyond the current result set

- `next_page: string or null`

  Token to retrieve the next page. Use this as the 'page' parameter in your next request

## Example

```bash
curl https://api.anthropic.com/v1/compliance/groups \
    -H 'anthropic-version: 2026-10-21' \
    -H "Authorization: Bearer $ANTHROPIC_COMPLIANCE_API_KEY"
```

### Response (200)

```json
{
  "data": [
    {
      "id": "rbac_group_012rppKaSVsmTo6NqRDXQXNF",
      "created_at": "2025-03-12T18:22:41.123456Z",
      "description": "All members of the engineering organization",
      "name": "Engineering Team",
      "roles": [
        "rbac_role_01SGBg3kEnZrdsVR2QmyJbvD",
        "rbac_role_01HtCd4mFoAseWS3RnzKcwE7"
      ],
      "source_type": "scim",
      "updated_at": "2025-03-14T09:05:17.456789Z"
    }
  ],
  "has_more": true,
  "next_page": "cGFnZV90b2tlbl9leGFtcGxlXzE3MzQ1Njc4OTA="
}
```