---
title: List Compliance Role Permissions
url: https://platform.claude.com/docs/en/api/compliance/organizations/roles/permissions/list
---

# List Compliance Role Permissions

**GET** `/v1/compliance/organizations/{org_uuid}/roles/{role_id}/permissions`

List Compliance Role Permissions

## Path parameters

- `org_uuid: string`

  The organization UUID

- `role_id: string`

  The role ID (tagged ID, e.g., rbac_role_abc123)

## Query parameters

- `limit: optional number`

  Maximum results (default: 500, max: 1000)

  default: 500, minimum: 1, maximum: 1000

- `page: optional string`

  Opaque pagination token from a previous response's `next_page` field. Pass this to retrieve the next page of results. Clients should treat this value as an opaque string and not attempt to parse or interpret its contents, as the format may change without notice.

## Headers

- `"anthropic-version": string`

  The version of the Claude API to use. Send an available version on every request. A request that sends any other value, including an empty one, returns a 400 error. This endpoint treats a request that omits this header as version `2023-06-01`; some other Compliance API endpoints return a 400 error instead.

  See [API versions](https://platform.claude.com/docs/en/api/versioning?sdk=http) for the available versions.

- `"x-api-key": optional string`

## Returns

- `data: array of object`

  List of permissions

  - `action: string`

    Action permitted on the resource

  - `resource_id: string`

    Identifier of the resource the permission applies to

  - `resource_type: string`

    Type of resource the permission applies to

- `has_more: boolean`

  Whether more records exist beyond the current result set

- `next_page: string or null`

  Token to retrieve the next page. Use this as the 'page' parameter in your next request

## Example

```bash
curl https://api.anthropic.com/v1/compliance/organizations/$ORG_UUID/roles/$ROLE_ID/permissions \
    -H 'anthropic-version: 2026-10-21' \
    -H "Authorization: Bearer $ANTHROPIC_COMPLIANCE_API_KEY"
```

### Response (200)

```json
{
  "data": [
    {
      "action": "claude_code",
      "resource_id": "a1b2c3d4-e5f6-4789-a012-3456789abcde",
      "resource_type": "organization"
    }
  ],
  "has_more": true,
  "next_page": "cGFnZV90b2tlbl9leGFtcGxlXzE3MzQ1Njc4OTA="
}
```