---
title: List Compliance Roles
url: https://platform.claude.com/docs/en/api/compliance/organizations/roles/list
---

# List Compliance Roles

**GET** `/v1/compliance/organizations/{org_uuid}/roles`

List Compliance Roles

## Path parameters

- `org_uuid: string`

  The organization UUID

## Query parameters

- `limit: optional number`

  Maximum results (default: 500, max: 1000)

  default: 500, minimum: 1, maximum: 1000

- `page: optional string`

  Opaque pagination token from a previous response's `next_page` field. Pass this to retrieve the next page of results. Clients should treat this value as an opaque string and not attempt to parse or interpret its contents, as the format may change without notice.

## Headers

- `"anthropic-version": string`

  The version of the Claude API to use. Send an available version on every request. A request that sends any other value, including an empty one, returns a 400 error. This endpoint treats a request that omits this header as version `2023-06-01`; some other Compliance API endpoints return a 400 error instead.

  See [API versions](https://platform.claude.com/docs/en/api/versioning?sdk=http) for the available versions.

- `"x-api-key": optional string`

## Returns

- `data: array of object`

  List of roles

  - `id: string`

    Role identifier (tagged ID)

  - `created_at: string or null`

    Role creation timestamp (RFC 3339)

    format: date-time

  - `description: string`

    Role description

  - `name: string`

    Role name

  - `updated_at: string or null`

    Role last-updated timestamp (RFC 3339)

    format: date-time

- `has_more: boolean`

  Whether more records exist beyond the current result set

- `next_page: string or null`

  Token to retrieve the next page. Use this as the 'page' parameter in your next request

## Example

```bash
curl https://api.anthropic.com/v1/compliance/organizations/$ORG_UUID/roles \
    -H 'anthropic-version: 2026-10-21' \
    -H "Authorization: Bearer $ANTHROPIC_COMPLIANCE_API_KEY"
```

### Response (200)

```json
{
  "data": [
    {
      "id": "rbac_role_01SGBg3kEnZrdsVR2QmyJbvD",
      "created_at": "2025-03-12T18:22:41.123456Z",
      "description": "Full administrative access to organization settings and members",
      "name": "Organization Admin",
      "updated_at": "2025-03-14T09:05:17.456789Z"
    }
  ],
  "has_more": true,
  "next_page": "cGFnZV90b2tlbl9leGFtcGxlXzE3MzQ1Njc4OTA="
}
```