---
title: List local sessions
url: https://platform.claude.com/docs/en/api/compliance/apps/sessions/local/list
---

# List local sessions

**GET** `/v1/compliance/apps/sessions/local`

List local sessions across the organizations the key may read.

Results are ordered by `created_at` descending. Pagination is
forward-only via `next_page`; there is no reverse cursor.

## Query parameters

- `created_at: optional object`

  - `gt: optional string`

    Only return sessions whose first inference call is strictly after this time (RFC 3339; a UTC offset is required).

    format: date-time

  - `gte: optional string`

    Only return sessions whose first inference call is at or after this time (RFC 3339; a UTC offset is required).

    format: date-time

  - `lt: optional string`

    Only return sessions whose first inference call is strictly before this time (RFC 3339; a UTC offset is required).

    format: date-time

  - `lte: optional string`

    Only return sessions whose first inference call is at or before this time (RFC 3339; a UTC offset is required).

    format: date-time

- `limit: optional number`

  Maximum results (default: 100, max: 500)

  default: 100, minimum: 1, maximum: 500

- `page: optional string`

  Opaque pagination token from a previous response's `next_page` field. Pass this to retrieve the next page of results. Clients should treat this value as an opaque string and not attempt to parse or interpret its contents, as the format may change without notice.

- `updated_at: optional object`

  - `gte: optional string`

    Only return sessions whose last inference call is at or after this time (RFC 3339; a UTC offset is required). Combines with the `created_at` filters and does not change the ordering or pagination. Use it to poll for sessions that have been active since a previous pass — a session that becomes active later can only enter the result, never leave it.

    format: date-time

## Headers

- `"anthropic-version": string`

  The version of the Claude API to use. Send an available version on every request. A request that sends any other value, including an empty one, returns a 400 error. This endpoint treats a request that omits this header as version `2023-06-01`; some other Compliance API endpoints return a 400 error instead.

  See [API versions](https://platform.claude.com/docs/en/api/versioning?sdk=http) for the available versions.

- `"x-api-key": optional string`

## Returns

- `data: array of object`

  Page of local sessions, ordered by `created_at` descending; ties are broken by a fixed server-side order. `updated_at` never participates in the ordering; the `updated_at.gte` query parameter filters on it without changing the order or the pagination cursor.

  - `type: "compliance_local_session"`

    default: compliance_local_session

  - `id: string`

    Local session identifier, prefixed `clls_`. Unique within the parent organization. Treat as an opaque string; the format may change without notice.

  - `created_at: string`

    Timestamp of the session's first retained inference call (RFC 3339, UTC). When a session's activity spans the child organization's retention boundary, calls older than the boundary are no longer reflected, so this value is the timestamp of the earliest retained call: always strictly after the boundary, never the boundary itself.

    format: date-time

  - `organization_uuid: string`

    UUID of the child organization the session belongs to

  - `product_surface: string or null`

    The product the session ran in: `cowork` (Cowork in Claude Desktop on the user's machine); `claude_code` (Claude Code); `claude_science` (Claude Science); `claude_in_chrome` (the Claude in Chrome browser extension's built-in chat); `office_agents/excel`, `office_agents/powerpoint`, `office_agents/word` or `office_agents/outlook` (Claude for Microsoft 365, by app); `office_agents/google_docs`, `office_agents/google_sheets` or `office_agents/google_slides` (the Claude add-ins for Google Docs, Google Sheets, and Google Slides, by app); or `office_agents` alone (Claude for Microsoft 365 or one of the Google add-ins, app not identified). New values appear as coverage expands; treat unrecognized values as opaque. `null` when the surface was not recorded.

  - `tags: map[string]`

    The tags that the session's latest retained inference call was sent with, as each tag key's text mapped to its value's text. A tag change shows after the session's next call. Empty when that call had no tags, such as one made in a project, or when the organization's tags aren't served.

  - `truncated: boolean`

    True when the session has more inference calls than the service can return for one session (100,000). The messages endpoint then returns only the session's earliest calls, up to that many, and ends before the session does; `updated_at` is a lower bound on the latest call and can differ between the list and retrieve endpoints. False for every session within that bound.

    default: false

  - `updated_at: string`

    Timestamp of the session's last retained inference call (RFC 3339, UTC). Always at or after `created_at`. When a session's activity spans the child organization's retention boundary, calls older than the boundary are no longer reflected — but because retention removes only the oldest calls, this value (unlike `created_at`) is unaffected until the entire session has aged out. On the list endpoint this value is a lower bound: for a session still active at a page boundary or the upper end of a `created_at` window it can momentarily lag the session's true last activity. Retrieving the session, or its messages, always reflects the exact latest retained call.

    format: date-time

  - `user: object`

    The authenticated user at the time of the session. Always set; `user.id` is always populated. `user.email_address` is null when the user's account has been deleted or the user is no longer a member of an organization the key may read.

    - `id: string`

      User identifier (tagged ID, prefixed `user_`). Always set, so attribution survives after the user's account is deleted or the user leaves the organizations the key may read.

    - `email_address: string or null`

      User's email address. Null when the user's account has been deleted or the user is no longer a member of an organization the key may read. The messages endpoint does not resolve email addresses; this field is always null there.

  - `workspace_id: string or null`

    Workspace identifier (tagged ID, prefixed `wrkspc_`). Null for sessions not attributed to a workspace.

- `next_page: string or null`

  Opaque pagination cursor (prefixed `page_`) for the next page. Null when there is no further page. Treat as an opaque string; the format may change without notice.

## Example

```bash
curl https://api.anthropic.com/v1/compliance/apps/sessions/local \
    -H 'anthropic-version: 2026-10-21' \
    -H "Authorization: Bearer $ANTHROPIC_COMPLIANCE_API_KEY"
```

### Response (200)

```json
{
  "data": [
    {
      "type": "compliance_local_session",
      "id": "clls_eyJ2IjoxLCJvIjoiOWEx…",
      "organization_uuid": "9a1e0000-0000-0000-0000-000000000000",
      "workspace_id": "wrkspc_01SvYKoWVRVHoEbwESNvzYdR",
      "user": {
        "id": "user_01GpKpLmNoPqRsTuVwXyZaBc",
        "email_address": "engineer@example.com"
      },
      "product_surface": "cowork",
      "created_at": "2026-07-09T14:02:11Z",
      "updated_at": "2026-07-09T15:47:33Z"
    }
  ]
}
```