---
title: List organization members' personal preferences
url: https://platform.claude.com/docs/en/api/compliance/organizations/user_preferences/list
---

# List organization members' personal preferences

**GET** `/v1/compliance/organizations/{org_uuid}/user_preferences`

This endpoint is in beta.

List the personal preferences of an organization's current members.

Returns each member's "Instructions for Claude" and Cowork "Global
instructions" text. Both are account-level settings: the same text is
returned under every Enterprise organization the member belongs to.
Any other organization, such as a Console organization or one on the
Team plan, returns a 404. Members are
listed in the order they joined the organization, oldest first; use
`limit` and `page` to paginate. A page may hold fewer than `limit`
rows, or none at all, without being the last page: the server bounds
the work it does per request. Follow `next_page` until it is `null`.

Both values are withheld for a member whose personal account was subject
to a domain claim and who chose to start fresh or did not respond to the
claim by its deadline. This includes text they saved later. The member is
treated as having set neither value. The same applies to a member who
started moving their account's data into an organization before
September 1, 2026 (UTC), even if the move didn't finish.

## Path parameters

- `org_uuid: string`

  The organization's UUID

## Query parameters

- `include_unset: optional boolean`

  When true, list every current member, with `null` for each value they have not set. By default only members with at least one value set are listed.

  default: false

- `limit: optional number`

  Maximum results (default: 20, max: 100)

  default: 20, minimum: 1, maximum: 100

- `page: optional string`

  Opaque pagination token from a previous response's `next_page` field. Pass this to retrieve the next page of results. Clients should treat this value as an opaque string and not attempt to parse or interpret its contents, as the format may change without notice.

- `"user_ids[]": optional array of string`

  Restrict the list to these users (max 10 per request). An entry that does not name a current member of the organization matches nothing. Omit to list every eligible member. Enumerate IDs via `GET /v1/compliance/organizations/{org_uuid}/users`.

  maxItems: 10

## Headers

- `"anthropic-version": string`

  The version of the Claude API to use. Send an available version on every request. A request that sends any other value, including an empty one, returns a 400 error. This endpoint treats a request that omits this header as version `2023-06-01`; some other Compliance API endpoints return a 400 error instead.

  See [API versions](https://platform.claude.com/docs/en/api/versioning?sdk=http) for the available versions.

- `"x-api-key": optional string`

## Returns

- `data: array of object`

  Current organization members in the order they joined the organization, oldest first. By default only members with at least one value set are listed; with `include_unset=true` every member is.

  - `conversation_preferences: string or null`

    The member's "Instructions for Claude" text from their personal settings, with leading and trailing whitespace removed. This field is `null` if the member hasn't set the text or has cleared it. The field is also `null` if the API withholds the text after a domain claim or an account move.

  - `cowork_global_instructions: string or null`

    The member's "Global instructions" text for Cowork, Claude's desktop agent, with leading and trailing whitespace removed. This field is `null` if the member hasn't set the text or has cleared it. The field is also `null` if the API withholds the text after a domain claim or an account move.

  - `user: object`

    The organization member.

    - `id: string`

      User identifier

    - `email_address: string`

      User's current email address

- `has_more: boolean`

  Whether there is a further page to request. A page can hold fewer records than `limit`, or none, and still have more: the server bounds the work it does per request.

- `next_page: string or null`

  Token to retrieve the next page. Use this as the 'page' parameter in your next request; `null` on the last page.

## Example

```bash
curl https://api.anthropic.com/v1/compliance/organizations/$ORG_UUID/user_preferences \
    -H 'anthropic-version: 2026-10-21' \
    -H "Authorization: Bearer $ANTHROPIC_COMPLIANCE_API_KEY"
```

### Response (200)

```json
{
  "data": [
    {
      "conversation_preferences": "Always answer in British English.",
      "cowork_global_instructions": "Prefer short status updates.",
      "user": {
        "id": "user_01WxYzAbCdEfGhJkMnPqRsTu",
        "email_address": "jane.doe@example.com"
      }
    }
  ],
  "has_more": true,
  "next_page": "cGFnZV90b2tlbl9leGFtcGxlXzE3MzQ1Njc4OTA="
}
```