---
title: List organization users
url: https://platform.claude.com/docs/en/api/compliance/organizations/users/list
---

# List organization users

**GET** `/v1/compliance/organizations/{org_uuid}/users`

List current user members of an organization.

## Path parameters

- `org_uuid: string`

  The organization UUID

## Query parameters

- `limit: optional number`

  Maximum results (default: 500, max: 1000)

  default: 500, minimum: 1, maximum: 1000

- `page: optional string`

  Opaque pagination token from a previous response's `next_page` field. Pass this to retrieve the next page of results. Clients should treat this value as an opaque string and not attempt to parse or interpret its contents, as the format may change without notice.

## Headers

- `"anthropic-version": string`

  The version of the Claude API to use. Send an available version on every request. A request that sends any other value, including an empty one, returns a 400 error. This endpoint treats a request that omits this header as version `2023-06-01`; some other Compliance API endpoints return a 400 error instead.

  See [API versions](https://platform.claude.com/docs/en/api/versioning?sdk=http) for the available versions.

- `"x-api-key": optional string`

## Returns

- `data: array of object`

  List of current organization members sorted by organization join date ascending

  - `id: string`

    User identifier (tagged ID)

  - `created_at: string`

    User account creation timestamp

    format: date-time

  - `email: string`

    User's current email address

  - `full_name: string`

    User's current full name

  - `organization_role: "admin" or "billing" or "claude_code_user" or 8 more`

    User's built-in role within the organization. This is distinct from any custom RBAC roles that may also be assigned.

    - `"admin"`

    - `"billing"`

    - `"claude_code_user"`

    - `"developer"`

    - `"managed"`

    - `"membership_admin"`

    - `"owner"`

    - `"parent_org_admin"`

    - `"parent_org_owner"`

    - `"primary_owner"`

    - `"user"`

- `has_more: boolean`

  Whether more records exist beyond the current result set

- `next_page: string or null`

  Token to retrieve the next page. Use this as the 'page' parameter in your next request

## Example

```bash
curl https://api.anthropic.com/v1/compliance/organizations/$ORG_UUID/users \
    -H 'anthropic-version: 2026-10-21' \
    -H "Authorization: Bearer $ANTHROPIC_COMPLIANCE_API_KEY"
```

### Response (200)

```json
{
  "data": [
    {
      "id": "user_01WxYzAbCdEfGhJkMnPqRsTu",
      "created_at": "2025-03-12T18:22:41.123456Z",
      "email": "jane.doe@example.com",
      "full_name": "Jane Doe",
      "organization_role": "admin"
    }
  ],
  "has_more": true,
  "next_page": "cGFnZV90b2tlbl9leGFtcGxlXzE3MzQ1Njc4OTA="
}
```