---
title: List organizations
url: https://platform.claude.com/docs/en/api/compliance/organizations/list
---

# List organizations

**GET** `/v1/compliance/organizations`

List organizations under the parent organization.

Returns organizations sorted by creation date in ascending order. Use
`limit` and `page` to paginate: each response includes `has_more` and a
`next_page` token to pass on the next request.

## Query parameters

- `limit: optional number`

  Maximum results (default: 1000, max: 1000)

  default: 1000, minimum: 1, maximum: 1000

- `page: optional string`

  Opaque pagination token from a previous response's `next_page` field. Pass this to retrieve the next page of results. Clients should treat this value as an opaque string and not attempt to parse or interpret its contents, as the format may change without notice.

## Headers

- `"anthropic-version": string`

  The version of the Claude API to use. Send an available version on every request. A request that sends any other value, including an empty one, returns a 400 error. This endpoint treats a request that omits this header as version `2023-06-01`; some other Compliance API endpoints return a 400 error instead.

  See [API versions](https://platform.claude.com/docs/en/api/versioning?sdk=http) for the available versions.

- `"x-api-key": optional string`

## Returns

- `data: array of object`

  List of organizations sorted by creation date, ascending

  - `created_at: string`

    Organization creation time (RFC 3339 format)

  - `name: string`

    Organization name

  - `uuid: string`

    Unique identifier for the organization (UUID format)

  - `organization_type: optional "claude_enterprise" or "claude_platform" or "claude_team" or null`

    The kind of organization: `claude_enterprise` for a claude.ai organization on the Enterprise plan, `claude_team` for a claude.ai organization on the Team plan, or `claude_platform` for a Claude Console organization. Null for an organization of any other kind. More values can be added; treat a value you don't recognize as you would null.

    - `"claude_enterprise"`

    - `"claude_platform"`

    - `"claude_team"`

- `has_more: boolean`

  Whether more records exist beyond the current result set

- `next_page: optional string or null`

  Token to retrieve the next page. Use this as the 'page' parameter in your next request

## Example

```bash
curl https://api.anthropic.com/v1/compliance/organizations \
    -H 'anthropic-version: 2026-10-21' \
    -H "Authorization: Bearer $ANTHROPIC_COMPLIANCE_API_KEY"
```

### Response (200)

```json
{
  "data": [
    {
      "created_at": "2025-03-12T18:22:41.123456+00:00",
      "name": "Acme Corp",
      "uuid": "a1b2c3d4-e5f6-4789-a012-3456789abcde",
      "organization_type": "claude_enterprise"
    }
  ],
  "has_more": true,
  "next_page": "cGFnZV90b2tlbl9leGFtcGxlXzE3MzQ1Njc4OTA="
}
```