---
title: List project attachments
url: https://platform.claude.com/docs/en/api/compliance/apps/projects/attachments/list
---

# List project attachments

**GET** `/v1/compliance/apps/projects/{project_id}/attachments`

List files and documents attached to a project.

List files and project documents attached to the project referenced by project_id.
This includes the IDs of attached files, and attached project documents.

The raw binary content of attached files can be downloaded using the
GET /v1/compliance/apps/chats/files/{claude_file_id}/content endpoint.

The text content of attached project documents can be fetched using the
GET /v1/compliance/apps/projects/documents/{claude_proj_doc_id} endpoint.

## Path parameters

- `project_id: string`

  The project ID, as the list endpoint returns it (e.g., claude_proj_abc123)

## Query parameters

- `limit: optional number`

  Maximum results (default: 20, max: 100)

  default: 20, minimum: 1, maximum: 100

- `page: optional string`

  Opaque pagination token from a previous response's `next_page` field. Pass this to retrieve the next page of results. Clients should treat this value as an opaque string and not attempt to parse or interpret its contents, as the format may change without notice.

## Headers

- `"anthropic-version": string`

  The version of the Claude API to use. Send an available version on every request. A request that sends any other value, including an empty one, returns a 400 error. This endpoint treats a request that omits this header as version `2023-06-01`; some other Compliance API endpoints return a 400 error instead.

  See [API versions](https://platform.claude.com/docs/en/api/versioning?sdk=http) for the available versions.

- `"x-api-key": optional string`

## Returns

- `data: array of ProjectFile or ProjectDoc`

  List of attachments sorted chronologically by created_at, tie break by id

  - `ProjectFile object`

    File attachment reference for compliance responses.

    - `type: "project_file"`

      Discriminator marking this as a binary file

      default: project_file

    - `id: string`

      File identifier (e.g., 'claude_file_abcd'). Opaque: in a project whose `is_coordinated` is true it starts with `claude_proj_file_`, and each save of the file gives it a new `id` and `created_at`, after which the old `id` is not found.

    - `created_at: string`

      Creation timestamp (RFC 3339 format)

      format: date-time

    - `filename: string`

      Display name of the file (e.g., 'document.pdf'). In a project whose `is_coordinated` is true, its path from the project's root.

    - `md5: string or null`

      Lowercase hex MD5 of the file's preferred downloadable variant, when recorded. Null otherwise. Use the per-file `/metadata` endpoint for the authoritative value.

    - `mime_type: string`

      MIME type of the file's preferred downloadable variant when one is recorded, else 'application/octet-stream'. Use the per-file `/metadata` endpoint for the authoritative value.

    - `size_bytes: number or null`

      Size in bytes of the file's preferred downloadable variant, when recorded. Null otherwise. Use the per-file `/metadata` endpoint for the authoritative value.

  - `ProjectDoc object`

    Project document attachment reference for compliance responses.

    - `type: "project_doc"`

      Discriminator marking this as a plain text document

      default: project_doc

    - `id: string`

      Project document identifier (e.g., 'claude_proj_doc_abcd')

    - `created_at: string`

      Creation timestamp (RFC 3339 format)

      format: date-time

    - `filename: string`

      Display name of the document (e.g., 'document.txt')

    - `mime_type: "text/plain"`

      MIME type of the project document, always set to plain text

      default: text/plain

    - `updated_at: string or null`

      Last-modified timestamp of the document. Reserved for future use — currently always null.

      format: date-time

- `has_more: boolean`

  Whether more records exist beyond the current result set

- `next_page: string or null`

  To get the next page, use the 'next_page' from the current response as the 'page' in your next request

## Example

```bash
curl https://api.anthropic.com/v1/compliance/apps/projects/$PROJECT_ID/attachments \
    -H 'anthropic-version: 2026-10-21' \
    -H "Authorization: Bearer $ANTHROPIC_COMPLIANCE_API_KEY"
```

### Response (200)

```json
{
  "data": [
    {
      "id": "id",
      "created_at": "2019-12-27T18:11:19.117Z",
      "filename": "filename",
      "md5": "md5",
      "mime_type": "mime_type",
      "size_bytes": 0,
      "type": "project_file"
    }
  ],
  "has_more": true,
  "next_page": "next_page"
}
```