---
title: List project collaborators
url: https://platform.claude.com/docs/en/api/compliance/apps/projects/collaborators/list
---

# List project collaborators

**GET** `/v1/compliance/apps/projects/{project_id}/collaborators`

List the users, groups, and organization-wide grants on a project.

Each entry represents one active role assignment on the project. Principals
are returned as a discriminated union on `type` — an individual user, an
RBAC group, the whole organization, or all holders of an organization-level
role.

## Path parameters

- `project_id: string`

  The project ID, as the list endpoint returns it (e.g., claude_proj_abc123)

## Query parameters

- `limit: optional number`

  Maximum results (default: 20, max: 100)

  default: 20, minimum: 1, maximum: 100

- `page: optional string`

  Opaque pagination token from a previous response's `next_page` field. Pass this to retrieve the next page of results. Clients should treat this value as an opaque string and not attempt to parse or interpret its contents, as the format may change without notice.

## Headers

- `"anthropic-version": string`

  The version of the Claude API to use. Send an available version on every request. A request that sends any other value, including an empty one, returns a 400 error. This endpoint treats a request that omits this header as version `2023-06-01`; some other Compliance API endpoints return a 400 error instead.

  See [API versions](https://platform.claude.com/docs/en/api/versioning?sdk=http) for the available versions.

- `"x-api-key": optional string`

## Returns

- `data: array of User or Group or Organization or OrganizationRole`

  List of collaborators sorted chronologically by granted_at, tie break by the underlying role-assignment UUID

  - `User object`

    An individual user granted a role on a project.

    - `type: "user"`

      Discriminator marking this as an individual user collaborator

      default: user

    - `granted_at: string`

      When this collaborator was granted access (RFC 3339 format)

      format: date-time

    - `role: "admin" or "editor" or "owner" or "viewer"`

      Role granted on the project

      - `"admin"`

      - `"editor"`

      - `"owner"`

      - `"viewer"`

    - `user_id: string or null`

      Identifier of the user granted access (tagged ID), or null if their account has since been deleted

  - `Group object`

    An RBAC group granted a role on a project.

    - `type: "group"`

      Discriminator marking this as a group collaborator

      default: group

    - `granted_at: string`

      When this collaborator was granted access (RFC 3339 format)

      format: date-time

    - `group_id: string`

      Identifier of the group granted access (tagged ID)

    - `role: "admin" or "editor" or "owner" or "viewer"`

      Role granted on the project

      - `"admin"`

      - `"editor"`

      - `"owner"`

      - `"viewer"`

  - `Organization object`

    An entire organization granted a role on a project.

    - `type: "organization"`

      Discriminator marking this as an organization-wide grant

      default: organization

    - `granted_at: string`

      When this collaborator was granted access (RFC 3339 format)

      format: date-time

    - `organization_uuid: string`

      UUID of the organization granted access

    - `role: "admin" or "editor" or "owner" or "viewer"`

      Role granted on the project

      - `"admin"`

      - `"editor"`

      - `"owner"`

      - `"viewer"`

  - `OrganizationRole object`

    All holders of an organization-level role granted a role on a project.

    - `type: "organization_role"`

      Discriminator marking this as a grant to all organization members holding a specific org-level role

      default: organization_role

    - `granted_at: string`

      When this collaborator was granted access (RFC 3339 format)

      format: date-time

    - `organization_role: string`

      The organization-level role whose holders are granted access

    - `role: "admin" or "editor" or "owner" or "viewer"`

      Role granted on the project

      - `"admin"`

      - `"editor"`

      - `"owner"`

      - `"viewer"`

- `has_more: boolean`

  Whether more records exist beyond the current result set

- `next_page: string or null`

  To get the next page, use the 'next_page' from the current response as the 'page' in your next request

## Example

```bash
curl https://api.anthropic.com/v1/compliance/apps/projects/$PROJECT_ID/collaborators \
    -H 'anthropic-version: 2026-10-21' \
    -H "Authorization: Bearer $ANTHROPIC_COMPLIANCE_API_KEY"
```

### Response (200)

```json
{
  "data": [
    {
      "granted_at": "2019-12-27T18:11:19.117Z",
      "role": "admin",
      "type": "user",
      "user_id": "user_id"
    }
  ],
  "has_more": true,
  "next_page": "next_page"
}
```