---
title: List projects
url: https://platform.claude.com/docs/en/api/compliance/apps/projects/list
---

# List projects

**GET** `/v1/compliance/apps/projects`

Lists project metadata with filtering capabilities. Results
are sorted chronologically (time ascending) by created_at.

## Query parameters

- `created_at: optional object`

  - `gt: optional string`

    Filter projects created after this time (RFC 3339 format). See `created_at.gte` for polling advice.

    format: date-time

  - `gte: optional string`

    Filter projects created at or after this time (RFC 3339 format). A newly created project can appear behind projects already returned, so when polling, start each window well before the previous poll began and deduplicate by `id`. A project can also join the list with earlier timestamps; omit the time filters to list those too.

    format: date-time

  - `lt: optional string`

    Filter projects created before this time (RFC 3339 format)

    format: date-time

  - `lte: optional string`

    Filter projects created at or before this time (RFC 3339 format)

    format: date-time

- `limit: optional number`

  Maximum results (default: 20, max: 100)

  default: 20, minimum: 1, maximum: 100

- `"organization_ids[]": optional array of string`

  Filter by organization IDs (accepts `org_...` or organization UUID). Enumerate IDs via `GET /v1/compliance/organizations`.

- `page: optional string`

  Opaque pagination token from a previous response's `next_page` field. Pass this to retrieve the next page of results. Clients should treat this value as an opaque string and not attempt to parse or interpret its contents, as the format may change without notice.

- `updated_at: optional object`

  - `gt: optional string`

    Filter projects updated after this time (RFC 3339 format)

    format: date-time

  - `gte: optional string`

    Filter projects updated at or after this time (RFC 3339 format)

    format: date-time

  - `lt: optional string`

    Filter projects updated before this time (RFC 3339 format)

    format: date-time

  - `lte: optional string`

    Filter projects updated at or before this time (RFC 3339 format)

    format: date-time

- `"user_ids[]": optional array of string`

  Filter by user IDs. Enumerate IDs via `GET /v1/compliance/organizations/{org_uuid}/users`.

## Headers

- `"anthropic-version": string`

  The version of the Claude API to use. Send an available version on every request. A request that sends any other value, including an empty one, returns a 400 error. This endpoint treats a request that omits this header as version `2023-06-01`; some other Compliance API endpoints return a 400 error instead.

  See [API versions](https://platform.claude.com/docs/en/api/versioning?sdk=http) for the available versions.

- `"x-api-key": optional string`

## Returns

- `data: array of object`

  List of projects sorted by creation date ascending. A page can hold fewer than `limit` projects, even none, while `has_more` is true.

  - `id: string`

    Project identifier. Opaque: more than one prefix is in use (`claude_proj_`, `chan_`), so compare identifiers as whole strings and read a project's kind from `is_coordinated`.

  - `created_at: string`

    Project creation timestamp

    format: date-time

  - `deleted_at: string or null`

    Timestamp when the project was deleted by an end user, or null otherwise. Always null when `is_coordinated` is true.

    format: date-time

  - `href: string or null`

    URL to view this project in claude.ai

  - `is_coordinated: boolean`

    If true, the project's conversations are remote sessions; if false, they are chats

  - `is_private: boolean`

    If false, the project is visible to all organization members; if true the project is accessible only to the creator and specified collaborators. Always true when `is_coordinated` is true.

  - `name: string`

    Project name

  - `organization_uuid: string`

    Organization UUID this project belongs to

  - `updated_at: string`

    Project last update timestamp. When `is_coordinated` is true, it moves only when the project's own record changes: a message in one of its sessions does not move it.

    format: date-time

  - `user: object or null`

    Project creator information, or null if the creator's account has been deleted or the creator is no longer a member of an organization the key may read

    - `id: string`

      User identifier (tagged ID)

    - `email_address: string`

      User's email address

  - `organization_id: string`

    **Deprecated**

    Organization identifier (tagged ID)

- `has_more: boolean`

  Whether more records exist beyond the current result set

- `next_page: string or null`

  Token to retrieve the next page. Use this as the 'page' parameter in your next request

## Example

```bash
curl https://api.anthropic.com/v1/compliance/apps/projects \
    -H 'anthropic-version: 2026-10-21' \
    -H "Authorization: Bearer $ANTHROPIC_COMPLIANCE_API_KEY"
```

### Response (200)

```json
{
  "data": [
    {
      "id": "claude_proj_abc123",
      "name": "Q4 Product Planning",
      "created_at": "2025-06-01T10:00:00Z",
      "updated_at": "2025-06-15T14:30:00Z",
      "is_private": true,
      "organization_id": "org_abc123",
      "organization_uuid": "abc12345-6789-0abc-def0-123456789abc",
      "user": {
        "id": "user_xyz456",
        "email_address": "user@example.com"
      },
      "href": "https://claude.ai/project/abcdef01-2345-6789-abcd-ef0123456789"
    }
  ],
  "has_more": true,
  "next_page": "page_eyJjcmVhdGVkX2F0IjoiMjAyNS0wNi0wMVQxMDowMDowMFoiLCJ1dWlkIjoiYWJjMTIzIn0="
}
```